---
title: Get Cost By Dimension
url: https://platform.claude.com/docs/en/api/beta/organization/analytics/cost/list
---

# Get Cost By Dimension

**GET** `/v1/organizations/analytics/cost`

Get cost in USD across a date range, broken out by dimension.

Returns one row per combination of the requested `group_by[]`
dimensions (and time bucket, when `time_bucket_width` is set) that has
cost in the range, ranked by spend or ordered by time bucket; every
combination is returned across pages. With no `group_by[]` and no
`time_bucket_width`, a single row aggregates the whole range. Includes
all cost, whether or not it is attributable to a seat user. Requires an
API key with the `read:analytics` scope, or an Admin API key. This
endpoint is in beta and is not available to organizations with HIPAA
readiness enabled: their API requests return a 400 error. A parent
organization's report across its child organizations leaves out the child
organizations that have HIPAA readiness enabled. If the parent has child
organizations and all of them have HIPAA readiness enabled, the request
returns a 400 error.

## Query parameters

- `starting_at: string`

  Start of range, inclusive. RFC 3339 tz-aware. Must be no earlier than 2026-01-01T00:00:00Z and, on the first page, on a UTC day no more than 456 days before the current UTC day.

  format: date-time

- `"actor_ids[]": optional array of string`

  Filter to usage attributed to specific identities, by tagged ID: a `user_...`, `svac_...` (service account), or `apikey_...` ID. An `apikey_` entry matches only usage attributed to the key itself, not usage on that key attributed to a user or service account (use `api_key_ids[]` for every request a key authenticated). Federated identities have no tagged ID; select them with `actor_types[]`. Use `group_by[]=actor` to break out per-identity values.

  maxItems: 100

- `"actor_types[]": optional array of BetaAnalyticsActorType`

  Filter to usage attributed to specific kinds of identity. Use `group_by[]=actor_type` to break out per-kind values.

  maxItems: 100

  - `"api_actor"`

  - `"federated_actor"`

  - `"service_account_actor"`

  - `"user_actor"`

- `"agent_ids[]": optional array of string`

  Filter to usage incurred by sessions of specific Claude Managed Agents agents. Use `group_by[]=agent_id` to break out per-agent values.

  maxItems: 100

- `"api_key_ids[]": optional array of string`

  Filter to usage authenticated by specific API keys, by tagged API key ID (`apikey_...`), whichever identity the usage is attributed to. Include an empty entry (`api_key_ids[]=`) to also match usage that no API key authenticated. Use `group_by[]=api_key_id` to break out per-key values; usage without a key has a null `api_key_id`.

  maxItems: 100

- `"claude_project_ids[]": optional array of string`

  Filter to usage in specific claude.ai Projects, by Project ID (for example `claude_proj_...` or `chan_...`), matched exactly. Usage outside a Project never matches. Use `group_by[]=claude_project_id` to break out per-Project values.

  maxItems: 100

- `"claude_tag_categories[]": optional array of BetaAnalyticsClaudeTagCategory`

  Filter to Claude Tag (Claude in Slack) usage in specific spend categories. Usage with no category never matches. Use `group_by[]=claude_tag_category` to break out per-category values.

  maxItems: 100

  - `"dm"`

  - `"engaged"`

  - `"monitoring"`

  - `"proactive"`

  - `"scheduled"`

- `"claude_tag_user_ids[]": optional array of string`

  Filter to Claude Tag (Claude in Slack) usage attributed to specific Slack users, by Slack user ID (for example `U0123ABCDEF`), not claude.ai user ID. Usage that is not Claude Tag, and Claude Tag usage not attributed to a single user, never matches. Use `group_by[]=claude_tag_user_id` to break out per-user values.

  maxItems: 100

- `"context_windows[]": optional array of BetaAnalyticsContextWindow`

  Filter to specific context-window pricing tiers. Use `group_by[]=context_window` to break out per-tier values.

  maxItems: 100

  - `"0-200k"`

  - `"200k-1M"`

- `"deployment_ids[]": optional array of string`

  Filter to usage incurred by Claude Managed Agents sessions that specific deployments started. Use `group_by[]=deployment_id` to break out per-deployment values.

  maxItems: 100

- `ending_at: optional string`

  End of range, exclusive. Required when `time_bucket_width` is set. Without `time_bucket_width`, defaults to the earlier of now and `starting_at` + 31 days. The range may span at most 31 days. With `claude_project_id` or a tag in `group_by[]`, the limit can be lower and `ending_at` can be required: see the `claude_project_id` row field and `group_by[]`. A `starting_at` or `ending_at` in the last second of a minute, such as 23:59:59, counts as the start of the next minute.

  format: date-time

- `"environment_ids[]": optional array of string`

  Filter to usage incurred by Claude Managed Agents sessions that ran in specific environments. Use `group_by[]=environment_id` to break out per-environment values.

  maxItems: 100

- `exclude_deleted_users: optional boolean`

  If true, omit rows whose `actor` is a `user_actor` with `deleted: true`. Requires `group_by[]=actor`. Rows for other actor types, and rows whose `actor` is null, are always kept. A page may contain fewer than `limit` rows; use `has_more` and `next_page` to paginate as usual.

  default: false

- `"group_by[]": optional array of BetaAnalyticsCostGroupBy or string`

  Dimensions to break cost out by (at most 5, not counting `cost_type` and `token_type`): one row per combination of their values with cost in the range (and per time bucket, when `time_bucket_width` is set), every combination returned across pages rather than a capped top set. `cost_type` and `token_type` do not count toward `limit`: `cost_type` returns one row per cost component (tokens, web search, code execution, and `session_usage`, Claude Managed Agents session time); `token_type` returns one row per token type, each with `cost_type: "tokens"`; combining both returns the per-token-type rows plus the web-search, code-execution and session-usage rows. When omitted, a single row aggregates the whole range. Also takes up to 5 claude.ai Project tags, as `tags.claude_project[<key>]`, such as `tags.claude_project[cost_code]`; these don't count toward the 5 dimensions. `tags.claude_apps[<key>]` tags work the same way, and the two kinds share the limit of 5. A `tags.claude_apps[<key>]` tag shows the chat or session's value for usage with no `claude_project_id`, and otherwise the Project's value. If the Project has no value for the key, it's null. A value set on a chat or session while it's in that Project may or may not count. With `time_bucket_width` "1h" or "1m", `group_by[]` takes only 1 tag. Grouping by a tag has the date-range limits given on the `claude_project_id` row field, and cannot be combined with `group_by[]=rbac_group_id` or the `rbac_group_ids[]` filter. For those date-range limits, one `tags.claude_apps[<key>]` key counts as grouping by Project. Beside `claude_project_id`, it needs daily buckets or none. Beside a Project tag or another `tags.claude_apps[<key>]` key, it counts as another dimension for those limits, though not toward the 5 dimensions. For a parent organization's API key, or where the organization can't use these tags, a request that groups by one gets a 400.

  maxItems: 100

  - `BetaAnalyticsCostGroupBy = "actor" or "actor_type" or "agent_id" or 20 more`

    - `"actor"`

    - `"actor_type"`

    - `"agent_id"`

    - `"api_key_id"`

    - `"claude_project_id"`

    - `"claude_tag_category"`

    - `"claude_tag_user_id"`

    - `"context_window"`

    - `"cost_type"`

    - `"deployment_id"`

    - `"environment_id"`

    - `"inference_geo"`

    - `"model"`

    - `"organization_id"`

    - `"product"`

    - `"rbac_group_id"`

    - `"service_tier"`

    - `"session_id"`

    - `"slack_channel_id"`

    - `"speed"`

    - `"token_type"`

    - `"user_profile_id"`

    - `"workspace_id"`

  - `string`

- `"inference_geos[]": optional array of BetaAnalyticsInferenceGeoFilter`

  Filter to specific inference regions. `not_available` matches rows where the region is unset. Use `group_by[]=inference_geo` to break out per-region values.

  maxItems: 100

  - `"global"`

  - `"not_available"`

  - `"us"`

- `limit: optional number`

  Number of rows per page (1-1000, default 20). `cost_type`/`token_type` fan-out rows (cost endpoint only) do not count toward this limit, so `data` can exceed it.

  default: 20, minimum: 1, maximum: 1000

- `"models[]": optional array of string`

  Models to include. Defaults to all models. Use `group_by[]=model` to break out per-model values.

  maxItems: 100

- `order: optional BetaAnalyticsUsageCostSortOrder`

  Sort direction of the `order_by` metric, or of the time buckets when `order_by` is `time` and `time_bucket_width` is set. Defaults to `desc`.

  - `"asc"`

  - `"desc"`

- `order_by: optional BetaAnalyticsCostOrderBy`

  Row order. A metric ranks rows by that metric in the `order` direction. `time` orders rows by time bucket in the `order` direction (newest first by default) and, within a bucket, by `amount`, highest first. `time` takes effect only with `time_bucket_width`; without it, `time` is the same as `amount`. Defaults to `amount`.

  - `"amount"`

  - `"list_amount"`

  - `"time"`

- `"organization_ids[]": optional array of string`

  Filter a parent organization's report to specific child organizations, by organization UUID or `org_` ID; an ID that is not one of its child organizations matches nothing. The report leaves out child organizations with HIPAA readiness enabled, and naming one returns a 400 error. Requires an API key created at the parent organization level. Use `group_by[]=organization_id` to break out per-organization values.

  maxItems: 100

- `page: optional string`

  Opaque cursor from a previous response's `next_page` field.

- `"products[]": optional array of BetaAnalyticsUsageCostProductFilter`

  Product surfaces to include. Defaults to all products.

  maxItems: 100

  - `"chat"`

  - `"chat_cowork_unified"`

  - `"claude_code"`

  - `"claude_console"`

  - `"claude_design"`

  - `"claude_in_chrome"`

  - `"claude_meetings"`

  - `"claude_tag"`

  - `"cowork"`

  - `"managed_agents_api"`

  - `"message_batches_api"`

  - `"messages_api"`

  - `"office_agent"`

  - `"science"`

- `"rbac_group_ids[]": optional array of string`

  Filter to usage attributed to specific RBAC groups. Accepts tagged RBAC group IDs (`rbac_group_...`) or bare group UUIDs. A row matches when the user belonged to any of the listed groups on the (UTC) day the usage occurred; usage with no group attribution never matches.

  maxItems: 100

- `"service_tiers[]": optional array of BetaAnalyticsServiceTier`

  Filter to specific service tiers. Use `group_by[]=service_tier` to break out per-tier values.

  maxItems: 100

  - `"batch"`

  - `"flex"`

  - `"flex_discount"`

  - `"priority"`

  - `"priority_on_demand"`

  - `"standard"`

- `"session_ids[]": optional array of string`

  Filter to usage incurred by specific Claude Managed Agents sessions, by tagged session ID (`sesn_...`). Use `group_by[]=session_id` to break out per-session values.

  maxItems: 100

- `"slack_channel_ids[]": optional array of string`

  Filter to usage originating from specific Slack channels. Use `group_by[]=slack_channel_id` to break out per-channel values.

  maxItems: 100

- `"speeds[]": optional array of BetaAnalyticsSpeed`

  Filter to fast or standard inference mode. Use `group_by[]=speed` to break out per-mode values.

  maxItems: 100

  - `"fast"`

  - `"standard"`

- `tags: optional object`

  Filters by tag value. `tags[claude_project][cost_code][]=CC4410` matches the tags of the claude.ai Project the usage ran in. `tags[claude_apps][cost_code][]=CC4410` matches the value that `tags.claude_apps[cost_code]` shows in `group_by[]`. Values for one key combine with OR, and different keys combine with AND. An empty value matches usage with no value for that key. A request may hold at most 20 values across all keys. A filter's keys and values are part of the URL, so they can appear in request logs. For a parent organization's API key, or where the organization can't use these tags, a request with this filter gets a 400.

  - `claude_apps: optional map[array of string]`

  - `claude_project: optional map[array of string]`

- `time_bucket_width: optional BetaAnalyticsTimeBucketWidth`

  Time-bucket granularity. When set, rows are returned per time bucket (one per bucket and dimension combination with usage) and each row's `starting_at` and `ending_at` are that bucket's bounds; the time bucket counts toward `limit`. `ending_at` is required when `time_bucket_width` is set, and with `time_bucket_width="1m"` the range may span at most 24 hours, or 6 hours when `group_by[]` has `claude_project_id` or a tag. When omitted, each row aggregates the requested range with `starting_at` and `ending_at` each rounded down to the hour.

  - `"1d"`

  - `"1h"`

  - `"1m"`

- `"user_profile_ids[]": optional array of string`

  Filter to usage attributed to specific user profiles, by tagged user profile ID (`uprof_...`). Use `group_by[]=user_profile_id` to break out per-profile values.

  maxItems: 100

- `"workspace_ids[]": optional array of string`

  Filter to usage in specific workspaces, by tagged workspace ID (`wrkspc_...`). Use `group_by[]=workspace_id` to break out per-workspace values.

  maxItems: 100

## Headers

- `"anthropic-version": optional string`

  The version of the Claude API you want to use.

  Read more about versioning and our version history [here](https://platform.claude.com/docs/en/api/versioning?sdk=http).

- `"anthropic-beta": array of AnthropicBeta`

  This endpoint is in beta: requests must send `analytics-usage-cost-2026-08-24` in this header.

  - `string`

  - `"computer-use-2024-10-22"`

  - `"computer-use-2025-01-24"`

  - `"output-128k-2025-02-19"`

  - `"mcp-client-2025-04-04"`

  - `"mcp-client-2025-11-20"`

  - `"dev-full-thinking-2025-05-14"`

  - `"interleaved-thinking-2025-05-14"`

  - `"code-execution-2025-05-22"`

  - `"context-1m-2025-08-07"`

  - `"context-management-2025-06-27"`

  - `"model-context-window-exceeded-2025-08-26"`

  - `"fast-mode-2026-02-01"`

  - `"output-300k-2026-03-24"`

  - `"user-profiles-2026-03-24"`

  - `"user-profiles-2026-08-18"`

  - `"user-profiles-2026-09-04"`

  - `"advisor-tool-2026-03-01"`

  - `"managed-agents-2026-04-01"`

  - `"dreaming-2026-04-21"`

  - `"thinking-token-count-2026-05-13"`

  - `"server-side-fallback-2026-06-01"`

  - `"server-side-fallback-2026-07-01"`

  - `"fallback-credit-2026-06-01"`

  - `"fallback-credit-2026-07-01"`

  - `"agent-memory-2026-07-22"`

  - `"mid-conversation-tool-changes-2026-07-01"`

  - `"compact-2026-01-12"`

  - `"computer-use-2025-11-24"`

  - `"mcp-tunnels-2026-06-22"`

  - `"structured-outputs-2025-11-13"`

  - `"task-budgets-2026-03-13"`

  - `"thinking-display-updates-2026-08-18"`

  - `"mid-conversation-output-config-2026-07-01"`

  - `"thinking-binding-controls-2026-08-01"`

  - `"mid-conversation-system-clear-at-2026-08-21"`

  - `"compact-2026-09-04"`

  - `"inline-tools-2026-09-15"`

  - `"mcp-client-2026-09-15"`

  - `"ce-plugins-2026-09-01"`

  - `"spend-limit-reads-2026-09-26"`

  - `"telemetry-destinations-2026-08-11"`

  - `"webhooks-2026-10-07"`

  - `"admin-user-sign-out-2026-10-08"`

  - `"message-threads-2026-08-12"`

  - `"analytics-usage-cost-2026-08-24"`

  - `"experimental-claude-tag-2026-10-21"`

  - `"admin-ip-allowlist-2026-10-22"`

  - `"ce-claude-code-managed-settings-2026-10-06"`

  - `"ce-connectors-2026-09-16"`

  - `"ce-project-tags-2026-10-09"`

  - `"efs-2026-10-01"`

  - `"google-managed-data-controls-2026-09-01"`

  - `"mcp-client-2026-11-21"`

  - `"platform-efs-attestation-2026-11-05"`

  - `"resumption-2026-10-08"`

  - `"thinking-display-titles-2026-12-01"`

  - `"user-profiles-billing-2026-10-01"`

## Returns

- `data: array of BetaAnalyticsCostItem`

  Rows for this page, in the order set by `order_by` and `order`: one per combination of the `group_by[]` dimensions (and per time bucket, when `time_bucket_width` is set) with usage or cost in the range, or a single row when neither is set. Rows split out by `cost_type` or `token_type` (cost endpoint only) stay adjacent and are ranked as one unit.

  - `cost: BetaAnalyticsCostMetrics`

    Cost for this row.

    - `amount: string`

      Amount (post-discount, pre-credit) in fractional cents (minor units).

    - `currency: string`

      Currency code for the cost amount. Currently always `"USD"`.

      default: USD

    - `list_amount: string`

      List-price amount (pre-discount) in fractional cents.

    - `requests: number or null`

      Number of API requests in this row's scope. Null when `group_by` includes `cost_type` or `token_type` (the count has no per-component attribution; read it from the ungrouped response). For sandbox / code-execution events, this counts execution spans rather than HTTP requests (these rows surface with `product: null`).

  - `ending_at: string`

    End of the period this row covers (exclusive), as an RFC 3339 UTC timestamp: the end of the row's time bucket when a time-bucket width is set; otherwise the requested `ending_at` (or, when omitted, the earlier of now and `starting_at` plus 31 days) rounded down to the hour, because without a time bucket the report covers whole hours.

    format: date-time

  - `group: BetaAnalyticsCostGroup`

    The dimension values this row's cost is broken out by.

    - `actor: BetaAnalyticsActor or null`

      The identity the usage is attributed to: the user if one is attributed, else the service account, else the federated (cloud-platform) identity, else the API key. Populated only when `actor` is in `group_by[]`; null for usage with no attributable identity, and for users' and federated identities' usage when the reader is a member who can see only some workspaces. Distinct identities the server cannot render also read null, each as its own row.

      - `BetaAnalyticsReportUserActor object`

        - `type: "user_actor"`

          Actor type. Always `"user_actor"`.

        - `deleted: boolean`

          True when the account has been deleted, or when the user is no longer a member of the organization or its associated organizations (for example, their membership was removed or they were deprovisioned via your identity provider). `email_address` and `name` follow the rules described on those fields. The `user_id` is still populated for reconciliation.

        - `email_address: string or null`

          The user's current email address, including for most users who are no longer members of the organization. Null when the account has been deleted and for system-minted service accounts. Can also be withheld (null) for a user who is no longer a member.

        - `name: string or null`

          The user's current full name. `"Deleted User"` when the account has been deleted, or when the user is no longer a member and the organization hides removed users' names. Otherwise null when the user has not set one, or when `email_address` is withheld.

        - `user_id: string`

          Tagged user ID.

      - `BetaAnalyticsServiceAccountActor object`

        - `type: "service_account_actor"`

        - `service_account_id: string`

          Tagged service account ID.

      - `BetaAnalyticsFederatedActor object`

        - `type: "federated_actor"`

        - `provider: BetaAnalyticsFederatedActorProvider`

          The trusted provider that asserted the caller's identity.

          - `BetaAnalyticsFederatedActorAWSProvider object`

            - `type: "aws"`

            - `account_id: string`

              The AWS account the organization is bound to.

            - `signed_principal: string`

              The AWS-signed ARN of the IAM principal that made the requests.

          - `BetaAnalyticsFederatedActorAzureProvider object`

            - `type: "azure"`

            - `subscription_id: string`

              The Azure subscription the organization is bound to.

          - `BetaAnalyticsFederatedActorGCPProvider object`

            - `type: "gcp"`

            - `project_number: string`

              The Google Cloud project the organization is bound to.

          - `BetaAnalyticsFederatedActorOIDCProvider object`

            - `type: "oidc"`

            - `issuer: string or null`

              The federation issuer's URL.

        - `subject: string or null`

          The provider's identifier for the caller: on `aws`, the IAM principal ARN (one role is one actor across its sessions); on `gcp`, the caller's IAM principal identifier as Google Cloud reports it, such as `serviceAccount:<email>`, `user:<email>`, or a `principal://...` URI.

      - `BetaAnalyticsAPIActor object`

        - `type: "api_actor"`

        - `api_key_id: string`

          Tagged API key ID.

    - `actor_type: BetaAnalyticsActorType or null`

      Kind of identity the usage is attributed to; matches `actor.type` when `actor` is set. Populated only when `actor_type` is in `group_by[]`.

      - `"api_actor"`

      - `"federated_actor"`

      - `"service_account_actor"`

      - `"user_actor"`

    - `agent_id: string or null`

      Claude Managed Agents agent whose session incurred the usage. Populated only when `agent_id` is in `group_by[]`; null for usage outside a managed session.

    - `api_key_id: string or null`

      API key that authenticated the requests, as a tagged API key ID, whichever identity `actor` resolves to. Populated only when `api_key_id` is in `group_by[]`; null for usage not authenticated by an API key.

    - `claude_project_id: string or null`

      claude.ai Project the usage ran in, as its Project ID (for example `claude_proj_...` or `chan_...`), never the Project name. Claude Enterprise organizations only: where the organization can't use this dimension, a request that groups or filters by it gets a 400. Null unless `claude_project_id` is in `group_by[]`; also null for usage outside a Project, for products that do not record a Project, for most usage from before Project IDs were captured, and for some usage that had no Project assigned when it ran. Grouping by it cannot be combined with `group_by[]=rbac_group_id` or the `rbac_group_ids[]` filter. Grouped only by it, by Project tags, or by both (on `/cost`, `cost_type` and `token_type` don't count as other dimensions), the date range may span at most 3 days with `time_bucket_width` "1h" and at most 6 hours with "1m"; a parent organization's API key can group by it only with daily buckets or none, and can't group by a Project tag. Grouping by it or a Project tag with any other dimension needs daily buckets or none, an `ending_at`, and a date range of at most 3 days; a parent organization's API key can't group that way.

    - `claude_tag_category: BetaAnalyticsClaudeTagCategory or null`

      Claude Tag (Claude in Slack) spend category: `engaged` (a person addressed Claude in a channel or thread), `proactive` (Claude responded without being addressed), `scheduled` (a scheduled routine ran), `monitoring` (Claude watching a channel it was asked to monitor), or `dm` (direct messages with Claude). Populated only when `claude_tag_category` is in `group_by[]`; null for usage that is not Claude Tag. New categories may be added over time.

      - `"dm"`

      - `"engaged"`

      - `"monitoring"`

      - `"proactive"`

      - `"scheduled"`

    - `claude_tag_user_id: string or null`

      Slack user ID (for example `U0123ABCDEF`) of the member the Claude Tag (Claude in Slack) usage is attributed to, not a claude.ai user ID. Populated only when `claude_tag_user_id` is in `group_by[]`; null for usage that is not Claude Tag and for Claude Tag usage that is not attributed to a single user (for example `monitoring`, and `proactive` usage Claude initiated), so per-user rows can sum to less than the Claude Tag total. Cannot be combined with `group_by[]=rbac_group_id` or the `rbac_group_ids[]` filter.

    - `context_window: BetaAnalyticsContextWindow or null`

      Context-window pricing tier of the usage or cost. Null unless `context_window` is in `group_by[]`; it can also be null on grouped rows with no context-window tier, such as code execution.

      - `"0-200k"`

      - `"200k-1M"`

    - `cost_type: BetaAnalyticsGroupedCostType or null`

      Cost component breakdown; null when returning the combined total.

      - `"code_execution"`

      - `"session_usage"`

      - `"tokens"`

      - `"web_search"`

    - `deployment_id: string or null`

      Deployment that started the Claude Managed Agents session. Populated only when `deployment_id` is in `group_by[]`; null for usage outside a managed session and for sessions no deployment started.

    - `environment_id: string or null`

      Claude Managed Agents environment the session ran in. Populated only when `environment_id` is in `group_by[]`; null for usage outside a managed session.

    - `inference_geo: BetaAnalyticsUsageCostInferenceGeo or null`

      Inference region of the usage or cost. Null unless `inference_geo` is in `group_by[]`; it can also be null on grouped rows where the region is not set (the rows that `inference_geos[]=not_available` matches).

      - `"global"`

      - `"us"`

    - `model: string or null`

      Model that produced the usage or cost, as a model name in the form the `models[]` filter accepts (for example, `claude-opus-5-5`). Null unless `model` is in `group_by[]`; it can also be null on grouped rows whose usage or cost is not attributed to a specific model, such as code execution or some flat fees.

    - `organization_id: string or null`

      UUID of the child organization the usage belongs to, on a parent organization's report across its children. Null unless `organization_id` is in `group_by[]`.

    - `product: string or null`

      Product surface that produced the usage or cost. Null unless product is in `group_by[]`; it can also be null on grouped rows whose usage cannot be attributed to a known surface. Values include `chat`, `claude_code`, `cowork`, `office_agent`, `claude_in_chrome`, `claude_design`, `claude_tag`, `chat_cowork_unified`, `claude_meetings`, and `science`. `claude_tag` is Claude Tag, the Claude product in Slack. `chat_cowork_unified` is Chat and Cowork unified, Cowork's features inside claude.ai chat: chat and Cowork usage by a member who has it turned on is reported under this value instead of `chat` or `cowork`. It is accepted as a filter only where Chat and Cowork unified is available. `claude_meetings` is work that Claude Meetings runs for the organization rather than for a user account. Some of that work is reported under `claude_code` instead, including work from before the organization's reports began to show `claude_meetings`. Other Claude Meetings usage, such as Claude using a member's connectors in a meeting, is reported as a member's own usage and not under `claude_meetings`. `science` is Claude Science. Use of the Claude Science plugin in chat and Cowork can be reported under `chat`, `cowork`, or `chat_cowork_unified` instead. `cc_security_autopatch` is work that Claude Security runs for the organization. Some unattributed usage is reported as "other".

    - `rbac_group_id: string or null`

      RBAC group (team) the usage is attributed to, in the public tagged `rbac_group_...` spelling — the same spelling the activity resources use for this key, so the same team has one id across resources and it round-trips as an `rbac_group_ids[]` filter value. Populated only when `rbac_group_id` is in `group_by[]`. Any-membership semantics: a user in several groups contributes their full usage to each of those groups' rows, so the named-group rows overlap and their sum can exceed the org total. A null value is the single unassigned row: users in no group on that (UTC) day. For the true org total, run the same query without `group_by[]`.

    - `service_tier: BetaAnalyticsServiceTier or null`

      Service tier the usage was served at. Populated only when `service_tier` is in `group_by[]`; null for usage with no service tier (for example, code execution).

      - `"batch"`

      - `"flex"`

      - `"flex_discount"`

      - `"priority"`

      - `"priority_on_demand"`

      - `"standard"`

    - `session_id: string or null`

      Claude Managed Agents session that incurred the usage. Populated only when `session_id` is in `group_by[]`; null for usage outside a managed session.

    - `slack_channel_id: string or null`

      Slack channel the usage originated from. Populated only when `slack_channel_id` is in `group_by[]`; null for usage outside Slack, for some Claude Tag usage that has no channel recorded, and for usage recorded before channel attribution was enabled.

    - `speed: BetaAnalyticsSpeed or null`

      Inference speed mode of the usage or cost: `fast` or `standard`. Null unless `speed` is in `group_by[]`.

      - `"fast"`

      - `"standard"`

    - `tags: map[map[string]] or null`

      The row's value for each tag in `group_by[]`, under its namespace, as in `{"claude_project": {"cost_code": "CC4410"}}`. A value is null for usage with no value for that key. Keys match ignoring case, so a row's key can differ in case from the key you sent. Under `claude_apps`, a value that isn't one of the key's values shows as `anthropic:unknown:<id>`, where `<id>` is the value's ID, or as `anthropic:unknown` if it has no ID. You can filter on these labels. Null unless a tag is in `group_by[]`.

    - `token_type: BetaAnalyticsTokenType or null`

      Token type when `cost_type` is `tokens`; null otherwise.

      - `"cache_creation.ephemeral_1h_input_tokens"`

      - `"cache_creation.ephemeral_5m_input_tokens"`

      - `"cache_read_input_tokens"`

      - `"output_tokens"`

      - `"uncached_input_tokens"`

    - `user_profile_id: string or null`

      User profile the usage was attributed to, as a tagged `uprof_` ID. Populated only when `user_profile_id` is in `group_by[]`; null for usage that named no profile.

    - `workspace_id: string or null`

      Workspace the usage occurred in, as a tagged workspace ID, including a Claude Platform organization's default workspace. Populated only when `workspace_id` is in `group_by[]`; null for usage in a Claude Enterprise organization's default workspace, which is its only workspace.

  - `starting_at: string`

    Start of the period this row covers (inclusive), as an RFC 3339 UTC timestamp: the start of the row's time bucket when a time-bucket width is set, otherwise the requested `starting_at` rounded down to the hour.

    format: date-time

- `data_refreshed_at: string or null`

  RFC 3339 timestamp of the export this response was served from. Null when no export yet covers any part of the requested range, in which case `data` is empty. Data beyond this watermark is incomplete; for stable results, set `ending_at` to this value or earlier. Data is typically refreshed every 4 hours. Values can be revised as late events arrive and reconciliation runs, until about 7 days after the end of the calendar month the usage falls in; for example, values for October 1 can change until about November 7.

  format: date-time

- `has_more: boolean`

  Whether another page is available. When true, pass `next_page` as the `page` parameter to fetch it.

- `next_page: string or null`

  Opaque cursor for the next page, or null when `has_more` is false. Pass it as the `page` parameter, keeping the other parameters unchanged. A cursor can expire after the underlying data refreshes; the request then returns HTTP 410 and pagination must restart from the first page.

## Errors

Any method can also return the general [HTTP errors](https://platform.claude.com/docs/en/api/errors?sdk=http).

Each code below is the value of `error.details.error_code` in the response body.

- `cmek_key_disabled` (HTTP status 400)

  The workspace's customer-managed encryption key is disabled or revoked. Re-enable the key, then retry.

## Example

```bash
curl -G https://api.anthropic.com/v1/organizations/analytics/cost \
    -H 'anthropic-version: 2026-10-21' \
    -H 'anthropic-beta: analytics-usage-cost-2026-08-24' \
    -H "Authorization: Bearer $ANTHROPIC_API_KEY" \
    -d 'starting_at=2026-09-01T00:00:00Z'
```

### Response (200)

```json
{
  "data": [
    {
      "cost": {
        "amount": "41280.000000",
        "currency": "USD",
        "list_amount": "51600.000000",
        "requests": 128
      },
      "ending_at": "2026-10-01T00:00:00Z",
      "group": {
        "actor": {
          "deleted": false,
          "email_address": "user@example.com",
          "name": "Jane Doe",
          "type": "user_actor",
          "user_id": "user_01WxYzAbCdEfGhJkMnPqRsTu"
        },
        "actor_type": "user_actor",
        "agent_id": "agent_01VHd3EAGJ6PLkP9LM7DDu3f",
        "api_key_id": "apikey_01BcDeFgHjKmNpQrStUvWxYz",
        "claude_project_id": "claude_proj_01Nm7PqRsTuVwXyZaBcDeFgH",
        "claude_tag_category": "dm",
        "claude_tag_user_id": "U0123ABCDEF",
        "context_window": "0-200k",
        "cost_type": "tokens",
        "deployment_id": "depl_01JFC6ihzZHtAuyHsaENdJhY",
        "environment_id": "env_017oTjuGedHtjhJauVC5xGJD",
        "inference_geo": "global",
        "model": "claude-opus-5-5",
        "organization_id": "12345678-1234-5678-1234-567812345678",
        "product": "chat",
        "rbac_group_id": "rbac_group_012rppKaSVsmTo6NqRDXQXNF",
        "service_tier": "standard",
        "session_id": "sesn_0187kPDyNCwibNNvfaPEApCJ",
        "slack_channel_id": "C0123ABCDEF",
        "speed": "fast",
        "tags": {
          "foo": {
            "foo": "string"
          }
        },
        "token_type": "cache_creation.ephemeral_1h_input_tokens",
        "user_profile_id": "uprof_01M33NeYUQK2WV9PpYcsPHLi",
        "workspace_id": "wrkspc_01AbCdEfGhJkLmNpQrStUvWx"
      },
      "starting_at": "2026-09-01T00:00:00Z"
    }
  ],
  "data_refreshed_at": "2026-10-01T04:02:11Z",
  "has_more": true,
  "next_page": "next_page"
}
```

## Example (Claude Platform on AWS)

```bash
curl -G https://aws-external-anthropic.$AWS_REGION.api.aws/v1/organizations/analytics/cost \
    -H 'anthropic-version: 2026-10-21' \
    -H 'anthropic-beta: analytics-usage-cost-2026-08-24' \
    --aws-sigv4 "aws:amz:$AWS_REGION:aws-external-anthropic" \
    --user "$AWS_ACCESS_KEY_ID:$AWS_SECRET_ACCESS_KEY" \
    -H "x-amz-security-token: $AWS_SESSION_TOKEN" \
    -H "anthropic-workspace-id: $ANTHROPIC_AWS_WORKSPACE_ID" \
    -d 'starting_at=2026-09-01T00:00:00Z'
```

## Example (Google Cloud, Anthropic managed)

```bash
curl -G https://claude.googleapis.com/v1/projects/$ANTHROPIC_GOOGLE_CLOUD_PROJECT/locations/global/claudeOrganization/invoke/v1/organizations/analytics/cost \
    -H 'anthropic-version: 2026-10-21' \
    -H 'anthropic-beta: analytics-usage-cost-2026-08-24' \
    -H "Authorization: Bearer $(gcloud auth application-default print-access-token)" \
    -d 'starting_at=2026-09-01T00:00:00Z'
```