---
title: Get Cost Over Time
url: https://platform.claude.com/docs/en/api/beta/organization/analytics/cost_report/list
---

# Get Cost Over Time

**GET** `/v1/organizations/analytics/cost_report`

[Legacy] Get cost in USD over time across a date range.

Returns cost bucketed by minute, hour, or day, optionally broken down by one or more `group_by[]` dimensions, such as model or cost type. Available to organizations on a Claude Enterprise plan. Requires an API key with the `read:analytics` scope.

This endpoint is one of the legacy Claude Enterprise usage and cost reports. For new integrations, use [`GET /v1/organizations/analytics/cost`](https://platform.claude.com/docs/en/api/beta/organization/analytics/cost/list?sdk=http) in the Usage and Cost Analytics API instead. To move an existing integration, see [Migrate from the Claude Enterprise usage and cost reports](https://platform.claude.com/docs/en/manage-claude/usage-cost-analytics-api?sdk=http#migrate-from-enterprise-analytics-reports).

## Query parameters

- `starting_at: string`

  Start of range, inclusive. RFC 3339 tz-aware. Must be no earlier than 2026-01-01T00:00:00Z and, on the first page, on a UTC day no more than 456 days before the current UTC day.

  format: date-time

- `bucket_width: optional "1d" or "1h" or "1m"`

  Time bucket granularity.

  default: 1d

  - `"1d"`

  - `"1h"`

  - `"1m"`

- `"claude_tag_categories[]": optional array of BetaAnalyticsClaudeTagCategory`

  Filter to Claude Tag (Claude in Slack) usage in specific spend categories. Usage with no category never matches. Use `group_by[]=claude_tag_category` to break out per-category values.

  maxItems: 100

  - `"dm"`

  - `"engaged"`

  - `"monitoring"`

  - `"proactive"`

  - `"scheduled"`

- `"claude_tag_user_ids[]": optional array of string`

  Filter to Claude Tag (Claude in Slack) usage attributed to specific Slack users, by Slack user ID (for example `U0123ABCDEF`), not claude.ai user ID. Usage that is not Claude Tag, and Claude Tag usage not attributed to a single user, never matches. Use `group_by[]=claude_tag_user_id` to break out per-user values.

  maxItems: 100

- `"context_windows[]": optional array of BetaAnalyticsContextWindow`

  Filter to specific context-window pricing tiers. Use `group_by[]=context_window` to break out per-tier values.

  maxItems: 100

  - `"0-200k"`

  - `"200k-1M"`

- `ending_at: optional string`

  End of range, exclusive. When omitted, defaults to the earlier of now and `starting_at` + 31 days. The range may span at most 31 days. A `starting_at` or `ending_at` in the last second of a minute, such as 23:59:59, counts as the start of the next minute.

  format: date-time

- `"group_by[]": optional array of "claude_tag_category" or "claude_tag_user_id" or "context_window" or 8 more`

  Dimensions to break each time bucket out by. Defaults to no grouping (one total per bucket). Each bucket reports at most its top 100 groups; a group beyond that cap has no row in that bucket (there is no remainder row), so grouped buckets are not exhaustive when a dimension has more than 100 distinct values.

  maxItems: 100

  - `"claude_tag_category"`

  - `"claude_tag_user_id"`

  - `"context_window"`

  - `"cost_type"`

  - `"inference_geo"`

  - `"model"`

  - `"product"`

  - `"rbac_group_id"`

  - `"slack_channel_id"`

  - `"speed"`

  - `"token_type"`

- `"inference_geos[]": optional array of BetaAnalyticsInferenceGeoFilter`

  Filter to specific inference regions. `not_available` matches rows where the region is unset. Use `group_by[]=inference_geo` to break out per-region values.

  maxItems: 100

  - `"global"`

  - `"not_available"`

  - `"us"`

- `limit: optional number`

  Maximum number of time buckets per page. Defaults and caps vary by `bucket_width` (`1d`: default 7, max 31; `1h`: default 24, max 168; `1m`: default 60, max 256).

  minimum: 1

- `"models[]": optional array of string`

  Models to include. Defaults to all models. Use `group_by[]=model` to break out per-model values.

  maxItems: 100

- `page: optional string`

  Opaque cursor from a previous response's `next_page` field.

- `"products[]": optional array of BetaAnalyticsProductFilter`

  Product surfaces to include. Defaults to all products. Use `group_by[]=product` to break out per-product values.

  maxItems: 100

  - `"chat"`

  - `"chat_cowork_unified"`

  - `"claude-tag"`

  - `"claude_code"`

  - `"claude_design"`

  - `"claude_in_chrome"`

  - `"claude_meetings"`

  - `"cowork"`

  - `"office_agent"`

  - `"science"`

- `"rbac_group_ids[]": optional array of string`

  Filter to usage attributed to specific RBAC groups. Accepts tagged RBAC group IDs (`rbac_group_...`) or bare group UUIDs. A row matches when the user belonged to any of the listed groups on the (UTC) day the usage occurred; usage with no group attribution never matches.

  maxItems: 100

- `"slack_channel_ids[]": optional array of string`

  Filter to usage originating from specific Slack channels. Use `group_by[]=slack_channel_id` to break out per-channel values.

  maxItems: 100

- `"speeds[]": optional array of "fast" or "standard"`

  Filter to fast or standard inference mode. Use `group_by[]=speed` to break out per-mode values.

  maxItems: 100

  - `"fast"`

  - `"standard"`

- `"user_ids[]": optional array of string`

  Filter to specific users by tagged user ID.

  maxItems: 100

## Headers

- `"anthropic-version": optional string`

  The version of the Claude API you want to use.

  Read more about versioning and our version history [here](https://platform.claude.com/docs/en/api/versioning?sdk=http).

## Returns

- `data: array of BetaAnalyticsCostReportTimeBucket`

  Time buckets for this page, oldest first: one per `bucket_width` interval, including intervals with no data (their `results` list is empty). A page holds at most `limit` buckets.

  - `ending_at: string`

    End of the time bucket (exclusive) in RFC 3339 format.

    format: date-time

  - `results: array of BetaAnalyticsCostBucketedResult`

    Rows for this time bucket. Empty when the bucket has no data; otherwise a single combined row when `group_by[]` is omitted, or one row per group (subject to the per-bucket group cap described on the `group_by[]` parameter).

    - `amount: string`

      Amount (post-discount, pre-credit) in fractional cents.

    - `claude_tag_category: BetaAnalyticsClaudeTagCategory or null`

      Claude Tag (Claude in Slack) spend category: `engaged` (a person addressed Claude in a channel or thread), `proactive` (Claude responded without being addressed), `scheduled` (a scheduled routine ran), `monitoring` (Claude watching a channel it was asked to monitor), or `dm` (direct messages with Claude). Populated only when `claude_tag_category` is in `group_by[]`; null for usage that is not Claude Tag. New categories may be added over time.

      - `"dm"`

      - `"engaged"`

      - `"monitoring"`

      - `"proactive"`

      - `"scheduled"`

    - `claude_tag_user_id: string or null`

      Slack user ID (for example `U0123ABCDEF`) of the member the Claude Tag (Claude in Slack) usage is attributed to, not a claude.ai user ID. Populated only when `claude_tag_user_id` is in `group_by[]`; null for usage that is not Claude Tag and for Claude Tag usage that is not attributed to a single user (for example `monitoring`, and `proactive` usage Claude initiated), so per-user rows can sum to less than the Claude Tag total. Cannot be combined with `group_by[]=rbac_group_id` or the `rbac_group_ids[]` filter.

    - `context_window: BetaAnalyticsContextWindow or null`

      Context-window pricing tier of the usage or cost. Null unless `context_window` is in `group_by[]`; it can also be null on grouped rows with no context-window tier, such as code execution.

      - `"0-200k"`

      - `"200k-1M"`

    - `cost_type: BetaAnalyticsCostType or null`

      Cost component when `group_by[]=cost_type`; null otherwise (amount is the combined total).

      - `"code_execution"`

      - `"tokens"`

      - `"web_search"`

    - `currency: string`

      Currency code for the cost amount. Currently always `"USD"`.

      default: USD

    - `inference_geo: "global" or "us" or null`

      Inference region of the usage or cost. Null unless `inference_geo` is in `group_by[]`; it can also be null on grouped rows where the region is not set (the rows that `inference_geos[]=not_available` matches).

      - `"global"`

      - `"us"`

    - `list_amount: string`

      List-price amount (pre-discount) in fractional cents.

    - `model: string or null`

      Model that produced the usage or cost, as a model name in the form the `models[]` filter accepts (for example, `claude-opus-5-5`). Null unless `model` is in `group_by[]`; it can also be null on grouped rows whose usage or cost is not attributed to a specific model, such as code execution or some flat fees.

    - `product: string or null`

      Product surface that produced the usage or cost. Null unless product is in `group_by[]`; it can also be null on grouped rows whose usage cannot be attributed to a known surface. Values include `chat`, `claude_code`, `cowork`, `office_agent`, `claude_in_chrome`, `claude_design`, `claude-tag`, `chat_cowork_unified`, `claude_meetings`, and `science`. `claude-tag` is Claude Tag, the Claude product in Slack. `chat_cowork_unified` is Chat and Cowork unified, Cowork's features inside claude.ai chat: chat and Cowork usage by a member who has it turned on is reported under this value instead of `chat` or `cowork`. It is accepted as a filter only where Chat and Cowork unified is available. `claude_meetings` is work that Claude Meetings runs for the organization rather than for a user account. Some of that work is reported under `claude_code` instead, including work from before the organization's reports began to show `claude_meetings`. Other Claude Meetings usage, such as Claude using a member's connectors in a meeting, is reported as a member's own usage and not under `claude_meetings`. `science` is Claude Science. Use of the Claude Science plugin in chat and Cowork can be reported under `chat`, `cowork`, or `chat_cowork_unified` instead. `cc_security_autopatch` is work that Claude Security runs for the organization. Some unattributed usage is reported as "other".

    - `rbac_group_id: string or null`

      RBAC group (team) the usage is attributed to, in the public tagged `rbac_group_...` spelling — the same spelling the activity resources use for this key, so the same team has one id across resources and it round-trips as an `rbac_group_ids[]` filter value. Populated only when `rbac_group_id` is in `group_by[]`. Any-membership semantics: a user in several groups contributes their full usage to each of those groups' rows, so the named-group rows overlap and their sum can exceed the org total. A null value is the single unassigned row: users in no group on that (UTC) day. For the true org total, run the same query without `group_by[]`.

    - `requests: number or null`

      Number of API requests in this row's scope. Null when `group_by` includes `cost_type` or `token_type` (the count has no per-component attribution; read it from the ungrouped response). For sandbox / code-execution events, this counts execution spans rather than HTTP requests (these rows surface with `product: null`).

    - `slack_channel_id: string or null`

      Slack channel the usage originated from. Populated only when `slack_channel_id` is in `group_by[]`; null for usage outside Slack, for some Claude Tag usage that has no channel recorded, and for usage recorded before channel attribution was enabled.

    - `speed: "fast" or "standard" or null`

      Inference speed mode of the usage or cost: `fast` or `standard`. Null unless `speed` is in `group_by[]`.

      - `"fast"`

      - `"standard"`

    - `token_type: BetaAnalyticsTokenType or null`

      Token type when `group_by[]=token_type` and `cost_type=tokens`; null otherwise.

      - `"cache_creation.ephemeral_1h_input_tokens"`

      - `"cache_creation.ephemeral_5m_input_tokens"`

      - `"cache_read_input_tokens"`

      - `"output_tokens"`

      - `"uncached_input_tokens"`

  - `starting_at: string`

    Start of the time bucket (inclusive) in RFC 3339 format.

    format: date-time

- `data_refreshed_at: string or null`

  RFC 3339 timestamp of the newest data refresh this request reads, determined when the first page is served. Later pages return the same value unless the first page returned null. Null when no export yet covers any part of the requested range, in which case every bucket's `results` list is empty. Buckets beyond this watermark are incomplete; for stable results, set `ending_at` to this value or earlier. Data is typically refreshed every 4 hours. Values can be revised as late events arrive and reconciliation runs, until about 7 days after the end of the calendar month the usage falls in; for example, values for October 1 can change until about November 7.

  format: date-time

- `has_more: boolean`

  Whether another page is available. When true, pass `next_page` as the `page` parameter to fetch it.

- `next_page: string or null`

  Opaque cursor for the next page, or null when `has_more` is false. Pass it as the `page` parameter, keeping the other parameters unchanged. A cursor can expire after the underlying data refreshes; the request then returns HTTP 410 and pagination must restart from the first page.

- `organization_id: string`

  ID of the Organization.

## Example

```bash
curl -G https://api.anthropic.com/v1/organizations/analytics/cost_report \
    -H 'anthropic-version: 2026-10-21' \
    -H "Authorization: Bearer $ANTHROPIC_API_KEY" \
    -d 'starting_at=2026-09-01T00:00:00Z'
```

### Response (200)

```json
{
  "data": [
    {
      "ending_at": "2019-12-27T18:11:19.117Z",
      "results": [
        {
          "amount": "amount",
          "claude_tag_category": "dm",
          "claude_tag_user_id": "U0123ABCDEF",
          "context_window": "0-200k",
          "cost_type": "code_execution",
          "currency": "USD",
          "inference_geo": "global",
          "list_amount": "list_amount",
          "model": "claude-opus-5-5",
          "product": "chat",
          "rbac_group_id": "rbac_group_012rppKaSVsmTo6NqRDXQXNF",
          "requests": 0,
          "slack_channel_id": "C0123ABCDEF",
          "speed": "fast",
          "token_type": "cache_creation.ephemeral_1h_input_tokens"
        }
      ],
      "starting_at": "2019-12-27T18:11:19.117Z"
    }
  ],
  "data_refreshed_at": "2019-12-27T18:11:19.117Z",
  "has_more": true,
  "next_page": "next_page",
  "organization_id": "org_013FP9SaFPBg7Kw7fetjn6cF"
}
```