---
title: Get Cost Report
url: https://platform.claude.com/docs/en/api/beta/organization/cost_report/retrieve
---

# Get Cost Report

**GET** `/v1/organizations/cost_report`

[Legacy] Get a report of your organization's Claude API costs in USD, aggregated into daily buckets.

This endpoint is part of the legacy Usage and Cost API. For new integrations, use [`GET /v1/organizations/analytics/cost`](https://platform.claude.com/docs/en/api/beta/organization/analytics/cost/list?sdk=http) in the Usage and Cost Analytics API instead. To move an existing integration, see [Migrate from the Usage and Cost API](https://platform.claude.com/docs/en/manage-claude/usage-cost-analytics-api?sdk=http#migrate-from-usage-cost-api).

## Query parameters

- `starting_at: string`

  Time buckets that start on or after this RFC 3339 timestamp will be returned.
  Each time bucket will be snapped to the start of the minute/hour/day in UTC.

  format: date-time

- `bucket_width: optional "1d"`

  Time granularity of the response data.

  default: 1d

- `ending_at: optional string`

  Time buckets that end before this RFC 3339 timestamp will be returned.

  format: date-time

- `"group_by[]": optional array of "description" or "workspace_id"`

  Group by any subset of the available options.

  - `"description"`

  - `"workspace_id"`

- `limit: optional number`

  Maximum number of time buckets to return in the response.

  default: 7, minimum: 1, maximum: 31

- `page: optional string`

  Optionally set to the `next_page` token from the previous response.

## Headers

- `"anthropic-version": optional string`

  The version of the Claude API you want to use.

  Read more about versioning and our version history [here](https://platform.claude.com/docs/en/api/versioning?sdk=http).

- `"anthropic-beta": optional array of AnthropicBeta`

  Optional header to specify the beta version(s) you want to use.

  - `string`

  - `"computer-use-2024-10-22"`

  - `"computer-use-2025-01-24"`

  - `"output-128k-2025-02-19"`

  - `"mcp-client-2025-04-04"`

  - `"mcp-client-2025-11-20"`

  - `"dev-full-thinking-2025-05-14"`

  - `"interleaved-thinking-2025-05-14"`

  - `"code-execution-2025-05-22"`

  - `"context-1m-2025-08-07"`

  - `"context-management-2025-06-27"`

  - `"model-context-window-exceeded-2025-08-26"`

  - `"fast-mode-2026-02-01"`

  - `"output-300k-2026-03-24"`

  - `"user-profiles-2026-03-24"`

  - `"user-profiles-2026-08-18"`

  - `"user-profiles-2026-09-04"`

  - `"advisor-tool-2026-03-01"`

  - `"managed-agents-2026-04-01"`

  - `"dreaming-2026-04-21"`

  - `"thinking-token-count-2026-05-13"`

  - `"server-side-fallback-2026-06-01"`

  - `"server-side-fallback-2026-07-01"`

  - `"fallback-credit-2026-06-01"`

  - `"fallback-credit-2026-07-01"`

  - `"agent-memory-2026-07-22"`

  - `"mid-conversation-tool-changes-2026-07-01"`

  - `"compact-2026-01-12"`

  - `"computer-use-2025-11-24"`

  - `"mcp-tunnels-2026-06-22"`

  - `"structured-outputs-2025-11-13"`

  - `"task-budgets-2026-03-13"`

  - `"thinking-display-updates-2026-08-18"`

  - `"mid-conversation-output-config-2026-07-01"`

  - `"thinking-binding-controls-2026-08-01"`

  - `"mid-conversation-system-clear-at-2026-08-21"`

  - `"compact-2026-09-04"`

  - `"inline-tools-2026-09-15"`

  - `"mcp-client-2026-09-15"`

  - `"ce-plugins-2026-09-01"`

  - `"spend-limit-reads-2026-09-26"`

  - `"telemetry-destinations-2026-08-11"`

  - `"webhooks-2026-10-07"`

  - `"admin-user-sign-out-2026-10-08"`

  - `"message-threads-2026-08-12"`

  - `"analytics-usage-cost-2026-08-24"`

  - `"experimental-claude-tag-2026-10-21"`

  - `"admin-ip-allowlist-2026-10-22"`

  - `"ce-claude-code-managed-settings-2026-10-06"`

  - `"ce-connectors-2026-09-16"`

  - `"ce-project-tags-2026-10-09"`

  - `"efs-2026-10-01"`

  - `"google-managed-data-controls-2026-09-01"`

  - `"mcp-client-2026-11-21"`

  - `"platform-efs-attestation-2026-11-05"`

  - `"resumption-2026-10-08"`

  - `"thinking-display-titles-2026-12-01"`

  - `"user-profiles-billing-2026-10-01"`

## Returns

- `BetaCostReport object`

  - `data: array of object`

    List of time buckets for this page, oldest first: one per `bucket_width` interval, including intervals with no costs (their `results` list is empty). A page holds at most `limit` buckets.

    - `ending_at: string`

      End of the time bucket (exclusive) in RFC 3339 format.

      format: date-time

    - `results: array of object`

      List of cost items for this time bucket. There may be multiple items if one or more `group_by[]` parameters are specified.

      - `amount: string`

        Cost amount in lowest currency units (e.g. cents) as a decimal string. For example, `"123.45"` in `"USD"` represents `$1.23`.

      - `context_window: BetaAnalyticsContextWindow or null`

        Input context window used. `null` if not grouping by description or for non-token costs.

        - `"0-200k"`

        - `"200k-1M"`

      - `cost_type: "code_execution" or "session_usage" or "tokens" or "web_search" or null`

        Type of cost. `null` if not grouping by description.

        - `"code_execution"`

        - `"session_usage"`

        - `"tokens"`

        - `"web_search"`

      - `currency: string`

        Currency code for the cost amount. Currently always `"USD"`.

      - `description: string or null`

        Description of the cost item. `null` if not grouping by description.

      - `inference_geo: BetaAnalyticsInferenceGeoFilter or null`

        Inference geo used matching requests' `inference_geo` parameter if set, otherwise the workspace's `default_inference_geo`.
        For models that do not support specifying `inference_geo` the value is `"not_available"`. Always `null` if not grouping by inference geo.

        - `"global"`

        - `"not_available"`

        - `"us"`

      - `model: string or null`

        Model name used. `null` if not grouping by description, for non-token costs, or for token costs with no model ID.

      - `service_tier: "batch" or "standard" or null`

        Service tier used. `null` if not grouping by description or for non-token costs.

        - `"batch"`

        - `"standard"`

      - `speed: "standard" or "fast" or null`

        Speed used. `null` if not grouping by description, or for non-token costs.

        - `"standard"`

        - `"fast"`

      - `token_type: BetaAnalyticsTokenType or null`

        Type of token. `null` if not grouping by description or for non-token costs.

        - `"cache_creation.ephemeral_1h_input_tokens"`

        - `"cache_creation.ephemeral_5m_input_tokens"`

        - `"cache_read_input_tokens"`

        - `"output_tokens"`

        - `"uncached_input_tokens"`

      - `workspace_id: string or null`

        ID of the Workspace this cost is associated with. `null` if not grouping by workspace or for the default workspace.

    - `starting_at: string`

      Start of the time bucket (inclusive) in RFC 3339 format.

      format: date-time

  - `has_more: boolean`

    Indicates if there are more results.

  - `next_page: string or null`

    Opaque cursor for the next page, or `null` when `has_more` is false. Pass it as the `page` parameter in the next request.

## Errors

Any method can also return the general [HTTP errors](https://platform.claude.com/docs/en/api/errors?sdk=http).

Each code below is the value of `error.details.error_code` in the response body.

- `report_page_too_large` (HTTP status 400)

  The requested page of the report has more usage than one page can hold. Send a lower `limit` and page through the rest.

- `too_many_report_groups` (HTTP status 400)

  A day in the report has usage in more groups than the report can return. The error message names the endpoint to use instead.

## Example

```bash
curl -G https://api.anthropic.com/v1/organizations/cost_report \
    -H 'anthropic-version: 2026-10-21' \
    -H "Authorization: Bearer $ANTHROPIC_API_KEY" \
    -d 'starting_at=2024-10-30T23:58:27.427722Z'
```

### Response (200)

```json
{
  "data": [
    {
      "ending_at": "2025-08-02T00:00:00Z",
      "results": [
        {
          "amount": "123.78912",
          "context_window": "0-200k",
          "cost_type": "tokens",
          "currency": "USD",
          "description": "Claude Opus 5.5 Usage - Input Tokens",
          "inference_geo": "global",
          "model": "claude-opus-5-5",
          "service_tier": "standard",
          "speed": "standard",
          "token_type": "cache_creation.ephemeral_1h_input_tokens",
          "workspace_id": "wrkspc_01AbCdEfGhJkLmNpQrStUvWx"
        }
      ],
      "starting_at": "2025-08-01T00:00:00Z"
    }
  ],
  "has_more": true,
  "next_page": "page_MjAyNS0wNS0xNFQwMDowMDowMFo="
}
```