---
title: Get Current Organization
url: https://platform.claude.com/docs/en/api/beta/organization/retrieve
---

# Get Current Organization

**GET** `/v1/organizations/me`

Retrieve information about the organization associated with the authenticated API key.

## Headers

- `"anthropic-version": optional string`

  The version of the Claude API you want to use.

  Read more about versioning and our version history [here](https://platform.claude.com/docs/en/api/versioning?sdk=http).

## Returns

- `BetaOrganization object`

  - `type: "organization"`

    Object type.

    For Organizations, this is always `"organization"`.

    default: organization

  - `id: string`

    ID of the Organization.

    format: uuid

  - `name: string`

    Name of the Organization.

## Example

```bash
curl https://api.anthropic.com/v1/organizations/me \
    -H 'anthropic-version: 2026-10-21' \
    -H "Authorization: Bearer $ANTHROPIC_API_KEY"
```

### Response (200)

```json
{
  "id": "12345678-1234-5678-1234-567812345678",
  "name": "Organization Name",
  "type": "organization"
}
```