---
title: Get Deployment
url: https://platform.claude.com/docs/en/api/beta/deployments/retrieve
---

# Get Deployment

**GET** `/v1/deployments/{deployment_id}`

Get Deployment

## Path parameters

- `deployment_id: string`

  Unique identifier of the deployment.

## Headers

- `"anthropic-version": optional string`

  The version of the Claude API you want to use.

  Read more about versioning and our version history [here](https://platform.claude.com/docs/en/api/versioning?sdk=http).

- `"anthropic-beta": optional array of AnthropicBeta`

  This endpoint is in beta: requests must send `managed-agents-2026-04-01` in this header.

  - `string`

  - `"computer-use-2024-10-22"`

  - `"computer-use-2025-01-24"`

  - `"output-128k-2025-02-19"`

  - `"mcp-client-2025-04-04"`

  - `"mcp-client-2025-11-20"`

  - `"dev-full-thinking-2025-05-14"`

  - `"interleaved-thinking-2025-05-14"`

  - `"code-execution-2025-05-22"`

  - `"context-1m-2025-08-07"`

  - `"context-management-2025-06-27"`

  - `"model-context-window-exceeded-2025-08-26"`

  - `"fast-mode-2026-02-01"`

  - `"output-300k-2026-03-24"`

  - `"user-profiles-2026-03-24"`

  - `"user-profiles-2026-08-18"`

  - `"user-profiles-2026-09-04"`

  - `"advisor-tool-2026-03-01"`

  - `"managed-agents-2026-04-01"`

  - `"dreaming-2026-04-21"`

  - `"thinking-token-count-2026-05-13"`

  - `"server-side-fallback-2026-06-01"`

  - `"server-side-fallback-2026-07-01"`

  - `"fallback-credit-2026-06-01"`

  - `"fallback-credit-2026-07-01"`

  - `"agent-memory-2026-07-22"`

  - `"mid-conversation-tool-changes-2026-07-01"`

  - `"compact-2026-01-12"`

  - `"computer-use-2025-11-24"`

  - `"mcp-tunnels-2026-06-22"`

  - `"structured-outputs-2025-11-13"`

  - `"task-budgets-2026-03-13"`

  - `"thinking-display-updates-2026-08-18"`

  - `"mid-conversation-output-config-2026-07-01"`

  - `"thinking-binding-controls-2026-08-01"`

  - `"mid-conversation-system-clear-at-2026-08-21"`

  - `"compact-2026-09-04"`

  - `"inline-tools-2026-09-15"`

  - `"mcp-client-2026-09-15"`

  - `"ce-plugins-2026-09-01"`

  - `"spend-limit-reads-2026-09-26"`

  - `"telemetry-destinations-2026-08-11"`

  - `"webhooks-2026-10-07"`

  - `"admin-user-sign-out-2026-10-08"`

  - `"message-threads-2026-08-12"`

  - `"analytics-usage-cost-2026-08-24"`

  - `"experimental-claude-tag-2026-10-21"`

  - `"admin-ip-allowlist-2026-10-22"`

  - `"ce-claude-code-managed-settings-2026-10-06"`

  - `"ce-connectors-2026-09-16"`

  - `"ce-project-tags-2026-10-09"`

  - `"efs-2026-10-01"`

  - `"google-managed-data-controls-2026-09-01"`

  - `"mcp-client-2026-11-21"`

  - `"platform-efs-attestation-2026-11-05"`

  - `"resumption-2026-10-08"`

  - `"thinking-display-titles-2026-12-01"`

  - `"user-profiles-billing-2026-10-01"`

- `"anthropic-workspace-id": optional string`

  Optional header to select the Workspace for this request. The value is a Workspace ID (for example, `wrkspc_011CZkZaBF1tNoB5wlCeusgy`).

  Only needed for credentials that can act on more than one Workspace. A credential that belongs to a specific Workspace may omit it; if sent, it must match that Workspace.

## Returns

- `BetaManagedAgentsDeployment object`

  A deployment is a configured instance of an agent — it binds the agent to everything needed to run it autonomously: an environment, credentials, initial events, and an optional schedule.

  - `type: "deployment"`

  - `id: string`

    Unique identifier for this deployment.

  - `agent: BetaManagedAgentsAgentReference`

    Reference to the agent this deployment runs, resolved to a concrete version.

    - `type: "agent"`

    - `id: string`

    - `version: number`

      format: int32

  - `archived_at: string or null`

    Time the deployment was archived. Null if not archived.

    format: date-time

  - `async_tools: BetaManagedAgentsSessionAsyncTools`

    Whether the agent can keep working and respond to messages while its tool calls run. Applies to each session created from this deployment.

    - `BetaManagedAgentsSessionAsyncToolsEnabled object`

      The agent can keep working while its tool calls run.

      - `type: "enabled"`

    - `BetaManagedAgentsSessionAsyncToolsDisabled object`

      The agent waits for the results of its tool calls before resuming work.

      - `type: "disabled"`

  - `created_at: string`

    Time the deployment was created.

    format: date-time

  - `description: string or null`

    Description of what the deployment does.

  - `environment_id: string`

    ID of the `environment` where sessions run.

  - `initial_events: array of BetaManagedAgentsDeploymentInitialEvent`

    Events sent to each session immediately after creation.

    - `BetaManagedAgentsDeploymentUserMessageEvent object`

      A user message sent to the session.

      - `type: "user.message"`

      - `content: array of BetaManagedAgentsTextBlock or BetaManagedAgentsImageBlock or BetaManagedAgentsDocumentBlock or BetaManagedAgentsRedactedBlock`

        Array of content blocks for the user message.

        - `BetaManagedAgentsTextBlock object`

          Regular text content.

          - `type: "text"`

          - `text: string`

            The text content.

            minLength: 1

        - `BetaManagedAgentsImageBlock object`

          Image content specified directly as base64 data or as a reference via a URL.

          - `type: "image"`

          - `source: BetaManagedAgentsBase64ImageSource or BetaManagedAgentsURLImageSource or BetaManagedAgentsFileImageSource`

            The source of the image data.

            - `BetaManagedAgentsBase64ImageSource object`

              Base64-encoded image data.

              - `type: "base64"`

              - `data: string`

                Base64-encoded image data.

                minLength: 1

              - `media_type: string`

                MIME type of the image (e.g., "image/png", "image/jpeg", "image/gif", "image/webp").

                minLength: 1

            - `BetaManagedAgentsURLImageSource object`

              Image referenced by URL.

              - `type: "url"`

              - `url: string`

                URL of the image to fetch.

                minLength: 1

            - `BetaManagedAgentsFileImageSource object`

              Image referenced by file ID.

              - `type: "file"`

              - `file_id: string`

                ID of a previously uploaded file.

                minLength: 1

        - `BetaManagedAgentsDocumentBlock object`

          Document content, either specified directly as base64 data, as text, or as a reference via a URL.

          - `type: "document"`

          - `source: BetaManagedAgentsBase64DocumentSource or BetaManagedAgentsPlainTextDocumentSource or BetaManagedAgentsURLDocumentSource or BetaManagedAgentsFileDocumentSource`

            The source of the document data.

            - `BetaManagedAgentsBase64DocumentSource object`

              Base64-encoded document data.

              - `type: "base64"`

              - `data: string`

                Base64-encoded document data.

                minLength: 1

              - `media_type: string`

                MIME type of the document (e.g., "application/pdf").

                minLength: 1

            - `BetaManagedAgentsPlainTextDocumentSource object`

              Plain text document content.

              - `type: "text"`

              - `data: string`

                The plain text content.

                minLength: 1

              - `media_type: "text/plain"`

                MIME type of the text content. Must be "text/plain".

            - `BetaManagedAgentsURLDocumentSource object`

              Document referenced by URL.

              - `type: "url"`

              - `url: string`

                URL of the document to fetch.

                minLength: 1

            - `BetaManagedAgentsFileDocumentSource object`

              Document referenced by file ID.

              - `type: "file"`

              - `file_id: string`

                ID of a previously uploaded file.

                minLength: 1

          - `context: optional string or null`

            Additional context about the document for the model.

          - `title: optional string or null`

            The title of the document.

        - `BetaManagedAgentsRedactedBlock object`

          Placeholder for content withheld by Anthropic model policy.

          - `type: "redacted"`

    - `BetaManagedAgentsDeploymentUserDefineOutcomeEvent object`

      An outcome the agent should work toward. The agent begins work on receipt.

      - `type: "user.define_outcome"`

      - `description: string`

        What the agent should produce. This is the task specification.

      - `rubric: BetaManagedAgentsFileRubric or BetaManagedAgentsTextRubric`

        How to grade the outcome. Text or file reference.

        - `BetaManagedAgentsFileRubric object`

          Rubric referenced by a file uploaded via the Files API.

          - `type: "file"`

          - `file_id: string`

            ID of the rubric file.

        - `BetaManagedAgentsTextRubric object`

          Rubric content provided inline as text.

          - `type: "text"`

          - `content: string`

            Rubric content. Plain text or markdown — the grader treats it as freeform text.

      - `max_iterations: optional number or null`

        Eval→revision cycles before giving up. Default 3, max 20.

        format: int32

    - `BetaManagedAgentsDeploymentSystemMessageEvent object`

      Privileged context for the accompanying turn and all subsequent turns, appended to the session's system context as a `role: "system"` turn rather than replacing the top-level system prompt.

      - `type: "system.message"`

      - `content: array of BetaManagedAgentsSystemContentBlock`

        System content blocks to append. Text-only.

        - `type: "text"`

        - `text: string`

          The text content.

          minLength: 1

  - `metadata: map[string]`

    Arbitrary key-value metadata. Maximum 16 pairs.

  - `name: string`

    Human-readable name.

  - `paused_reason: BetaManagedAgentsDeploymentPausedReason or null`

    Why the deployment is `paused`. Non-null exactly when `status` is `paused`; null otherwise.

    - `BetaManagedAgentsManualDeploymentPausedReason object`

      The caller invoked the pause endpoint on the deployment.

      - `type: "manual"`

    - `BetaManagedAgentsErrorDeploymentPausedReason object`

      A scheduled fire recorded a failed run whose error auto-pauses the deployment.

      - `type: "error"`

      - `error: BetaManagedAgentsDeploymentPausedReasonErrorObject`

        The failed run's error.

        - `BetaManagedAgentsEnvironmentArchivedDeploymentPausedReasonErrorObject object`

          The deployment's environment was archived.

          - `type: "environment_archived_error"`

        - `BetaManagedAgentsAgentArchivedDeploymentPausedReasonErrorObject object`

          The deployment's agent was archived.

          - `type: "agent_archived_error"`

        - `BetaManagedAgentsEnvironmentNotFoundDeploymentPausedReasonErrorObject object`

          The deployment's environment no longer exists.

          - `type: "environment_not_found_error"`

        - `BetaManagedAgentsVaultNotFoundDeploymentPausedReasonErrorObject object`

          A vault referenced by the deployment no longer exists.

          - `type: "vault_not_found_error"`

        - `BetaManagedAgentsFileNotFoundDeploymentPausedReasonErrorObject object`

          A file resource referenced by the deployment no longer exists.

          - `type: "file_not_found_error"`

        - `BetaManagedAgentsSessionResourceNotFoundDeploymentPausedReasonErrorObject object`

          A referenced resource no longer exists and its kind was not reported.

          - `type: "session_resource_not_found_error"`

        - `BetaManagedAgentsWorkspaceArchivedDeploymentPausedReasonErrorObject object`

          The deployment's workspace was archived.

          - `type: "workspace_archived_error"`

        - `BetaManagedAgentsOrganizationDisabledDeploymentPausedReasonErrorObject object`

          The deployment's organization is disabled.

          - `type: "organization_disabled_error"`

        - `BetaManagedAgentsMemoryStoreArchivedDeploymentPausedReasonErrorObject object`

          A memory store referenced by the deployment is archived.

          - `type: "memory_store_archived_error"`

        - `BetaManagedAgentsSkillNotFoundDeploymentPausedReasonErrorObject object`

          A skill referenced by the deployment's agent no longer exists.

          - `type: "skill_not_found_error"`

        - `BetaManagedAgentsVaultArchivedDeploymentPausedReasonErrorObject object`

          A vault referenced by the deployment is archived.

          - `type: "vault_archived_error"`

        - `BetaManagedAgentsUnknownDeploymentPausedReasonErrorObject object`

          An unrecognized error auto-paused the deployment. A fallback variant; matches a run whose `error.type` is `unknown_error`.

          - `type: "unknown_error"`

        - `BetaManagedAgentsSelfHostedResourcesUnsupportedDeploymentPausedReasonErrorObject object`

          The deployment configures resources, but its environment is self-hosted and cannot mount them.

          - `type: "self_hosted_resources_unsupported_error"`

        - `BetaManagedAgentsMCPEgressBlockedDeploymentPausedReasonErrorObject object`

          An MCP server host used by the deployment's agent is blocked by the environment's network policy.

          - `type: "mcp_egress_blocked_error"`

  - `resources: array of BetaManagedAgentsSessionResourceConfig`

    Resources attached to sessions created from this deployment. Echoes the input minus write-only credentials.

    - `BetaManagedAgentsGitHubRepositoryResourceConfig object`

      A GitHub repository mounted into each session's container. The authorization token is write-only and never returned.

      - `type: "github_repository"`

      - `url: string`

        Github URL of the repository

      - `checkout: optional BetaManagedAgentsBranchCheckout or BetaManagedAgentsCommitCheckout or null`

        Branch or commit to check out. Defaults to the repository's default branch.

        - `BetaManagedAgentsBranchCheckout object`

          - `type: "branch"`

          - `name: string`

            Branch name to check out.

            minLength: 1, maxLength: 255

        - `BetaManagedAgentsCommitCheckout object`

          - `type: "commit"`

          - `sha: string`

            Full commit SHA to check out.

            minLength: 7, maxLength: 64, pattern: ^[0-9a-fA-F]+$

      - `mount_path: optional string or null`

        Mount path in the container. Defaults to `/workspace/<repo-name>`.

    - `BetaManagedAgentsFileResourceConfig object`

      A file mounted into each session's container.

      - `type: "file"`

      - `file_id: string`

        ID of a previously uploaded file.

      - `mount_path: optional string or null`

        Mount path in the container. Defaults to `/mnt/session/uploads/<file_id>`.

    - `BetaManagedAgentsMemoryStoreResourceConfig object`

      A memory store attached to each session created from this deployment.

      - `type: "memory_store"`

      - `memory_store_id: string`

        The memory store ID (memstore_...). Must belong to the caller's organization and workspace.

      - `access: optional "read_write" or "read_only" or null`

        Access mode for the mounted store. Defaults to `read_write`. `read_only` mounts the store as a read-only filesystem.

        - `"read_write"`

        - `"read_only"`

      - `instructions: optional string or null`

        Per-attachment guidance for the agent on how to use this store. Rendered into the memory section of the system prompt. Max 4096 chars.

  - `schedule: BetaManagedAgentsSchedule or null`

    Recurring cron schedule. Presence enables scheduled execution; null means manual-only. Includes computed timestamps (next fire times, last run) on the cron variant.

    - `type: "cron"`

    - `expression: string`

      5-field POSIX cron expression: minute hour day-of-month month day-of-week (e.g., "0 9 * * 1-5" for weekdays at 9am). Day-of-week is 0-7 where 0 and 7 both mean Sunday. Extended cron syntax - seconds or year fields, and the special characters L, W, #, and ? - is not supported, nor are predefined shortcuts (@daily).

      minLength: 1, maxLength: 256

    - `timezone: string`

      IANA timezone identifier (e.g., "America/Los_Angeles", "UTC").

      minLength: 1

    - `last_run_at: optional string or null`

      Time the most recent scheduled run actually started. Null until one completes; preserved after the deployment is archived. Manual runs do not update this.

      format: date-time

    - `upcoming_runs_at: optional array of string`

      Up to 5 timestamps of upcoming cron occurrences. Non-empty for active and paused deployments (reflects what the schedule would do if unpaused); empty once the deployment is archived (`archived_at` set). Each fire is offset by a small per-schedule jitter, so a run will actually start at or shortly after its listed time.

  - `status: BetaManagedAgentsDeploymentStatus`

    Computed status of the deployment: `active` or `paused`. Archived deployments report `active` with `archived_at` set.

    - `"active"`

      The deployment is active and can run sessions. Archived deployments also report this status; check `archived_at` to distinguish them.

    - `"paused"`

      The deployment is paused. Autonomous triggers are suppressed; manual runs are still permitted.

  - `updated_at: string`

    Time the deployment was last updated.

    format: date-time

  - `vault_ids: array of string`

    Vault IDs supplying stored credentials for sessions created from this deployment.

  - `budget: optional BetaManagedAgentsBudgetLimit or null`

    Spend ceiling stamped onto each session created from this deployment. Absent when no budget is set.

    - `type: "limit"`

    - `max_list_cost: BetaMonetaryAmount`

      Maximum list cost the session may accrue. List price is used regardless of any negotiated discount, so the cap fires at or before the actual charge.

      - `amount: string`

        Amount in minor units of the currency, as an integer decimal string with no leading zeros: "2500" is $25.00 and "50" is fifty cents. A string rather than a number so no float rounding is ever applied.

        maxLength: 19, pattern: ^(0|[1-9]\d*)$

      - `currency: BetaCurrency`

        Uppercase ISO-4217 currency code. `USD` is the only currency currently supported; the accepted set is closed and grows only when a new currency is priced.

## Example

```bash
curl https://api.anthropic.com/v1/deployments/$DEPLOYMENT_ID \
    -H 'anthropic-version: 2026-10-21' \
    -H 'anthropic-beta: managed-agents-2026-04-01' \
    -H "Authorization: Bearer $ANTHROPIC_API_KEY"
```

### Response (200)

```json
{
  "id": "depl_011CZkZcDH3vPqd7xnEfwTai",
  "agent": {
    "id": "agent_011CZkYpogX7uDKUyvBTophP",
    "type": "agent",
    "version": 1
  },
  "archived_at": null,
  "async_tools": {
    "type": "disabled"
  },
  "created_at": "2026-03-15T10:00:00Z",
  "description": "Compiles yesterday's orders into a report every weekday morning.",
  "environment_id": "env_011CZkZ9X2dpNyB7HsEFoRfW",
  "initial_events": [
    {
      "content": [
        {
          "text": "Compile yesterday's orders into report.md.",
          "type": "text"
        }
      ],
      "type": "user.message"
    }
  ],
  "metadata": {},
  "name": "Daily order report",
  "paused_reason": null,
  "resources": [],
  "schedule": {
    "expression": "0 9 * * 1-5",
    "timezone": "America/Los_Angeles",
    "type": "cron",
    "last_run_at": "2026-03-16T16:00:09Z",
    "upcoming_runs_at": [
      "2026-03-17T16:00:00Z",
      "2026-03-18T16:00:00Z"
    ]
  },
  "status": "active",
  "type": "deployment",
  "updated_at": "2026-03-15T10:00:00Z",
  "vault_ids": [
    "vlt_011CZkZDLs7fYzm1hXNPeRjv"
  ],
  "budget": {
    "max_list_cost": {
      "amount": "2500",
      "currency": "USD"
    },
    "type": "limit"
  }
}
```

## Example (Claude Platform on AWS)

```bash
curl https://aws-external-anthropic.$AWS_REGION.api.aws/v1/deployments/$DEPLOYMENT_ID \
    -H 'anthropic-version: 2026-10-21' \
    -H 'anthropic-beta: managed-agents-2026-04-01' \
    --aws-sigv4 "aws:amz:$AWS_REGION:aws-external-anthropic" \
    --user "$AWS_ACCESS_KEY_ID:$AWS_SECRET_ACCESS_KEY" \
    -H "x-amz-security-token: $AWS_SESSION_TOKEN" \
    -H "anthropic-workspace-id: $ANTHROPIC_AWS_WORKSPACE_ID"
```

## Example (Google Cloud, Anthropic managed)

```bash
curl https://claude.googleapis.com/v1/projects/$ANTHROPIC_GOOGLE_CLOUD_PROJECT/locations/global/workspaces/$ANTHROPIC_GOOGLE_CLOUD_WORKSPACE_ID/invoke/v1/deployments/$DEPLOYMENT_ID \
    -H 'anthropic-version: 2026-10-21' \
    -H 'anthropic-beta: managed-agents-2026-04-01' \
    -H "Authorization: Bearer $(gcloud auth application-default print-access-token)"
```