---
title: Get Deployment Run
url: https://platform.claude.com/docs/en/api/beta/deployment_runs/retrieve
---

# Get Deployment Run

**GET** `/v1/deployment_runs/{deployment_run_id}`

Get Deployment Run

## Path parameters

- `deployment_run_id: string`

  Unique identifier of the deployment run.

## Headers

- `"anthropic-version": optional string`

  The version of the Claude API you want to use.

  Read more about versioning and our version history [here](https://platform.claude.com/docs/en/api/versioning?sdk=http).

- `"anthropic-beta": optional array of AnthropicBeta`

  This endpoint is in beta: requests must send `managed-agents-2026-04-01` in this header.

  - `string`

  - `"computer-use-2024-10-22"`

  - `"computer-use-2025-01-24"`

  - `"output-128k-2025-02-19"`

  - `"mcp-client-2025-04-04"`

  - `"mcp-client-2025-11-20"`

  - `"dev-full-thinking-2025-05-14"`

  - `"interleaved-thinking-2025-05-14"`

  - `"code-execution-2025-05-22"`

  - `"context-1m-2025-08-07"`

  - `"context-management-2025-06-27"`

  - `"model-context-window-exceeded-2025-08-26"`

  - `"fast-mode-2026-02-01"`

  - `"output-300k-2026-03-24"`

  - `"user-profiles-2026-03-24"`

  - `"user-profiles-2026-08-18"`

  - `"user-profiles-2026-09-04"`

  - `"advisor-tool-2026-03-01"`

  - `"managed-agents-2026-04-01"`

  - `"dreaming-2026-04-21"`

  - `"thinking-token-count-2026-05-13"`

  - `"server-side-fallback-2026-06-01"`

  - `"server-side-fallback-2026-07-01"`

  - `"fallback-credit-2026-06-01"`

  - `"fallback-credit-2026-07-01"`

  - `"agent-memory-2026-07-22"`

  - `"mid-conversation-tool-changes-2026-07-01"`

  - `"compact-2026-01-12"`

  - `"computer-use-2025-11-24"`

  - `"mcp-tunnels-2026-06-22"`

  - `"structured-outputs-2025-11-13"`

  - `"task-budgets-2026-03-13"`

  - `"thinking-display-updates-2026-08-18"`

  - `"mid-conversation-output-config-2026-07-01"`

  - `"thinking-binding-controls-2026-08-01"`

  - `"mid-conversation-system-clear-at-2026-08-21"`

  - `"compact-2026-09-04"`

  - `"inline-tools-2026-09-15"`

  - `"mcp-client-2026-09-15"`

  - `"ce-plugins-2026-09-01"`

  - `"spend-limit-reads-2026-09-26"`

  - `"telemetry-destinations-2026-08-11"`

  - `"webhooks-2026-10-07"`

  - `"admin-user-sign-out-2026-10-08"`

  - `"message-threads-2026-08-12"`

  - `"analytics-usage-cost-2026-08-24"`

  - `"experimental-claude-tag-2026-10-21"`

  - `"admin-ip-allowlist-2026-10-22"`

  - `"ce-claude-code-managed-settings-2026-10-06"`

  - `"ce-connectors-2026-09-16"`

  - `"ce-project-tags-2026-10-09"`

  - `"efs-2026-10-01"`

  - `"google-managed-data-controls-2026-09-01"`

  - `"mcp-client-2026-11-21"`

  - `"platform-efs-attestation-2026-11-05"`

  - `"resumption-2026-10-08"`

  - `"thinking-display-titles-2026-12-01"`

  - `"user-profiles-billing-2026-10-01"`

- `"anthropic-workspace-id": optional string`

  Optional header to select the Workspace for this request. The value is a Workspace ID (for example, `wrkspc_011CZkZaBF1tNoB5wlCeusgy`).

  Only needed for credentials that can act on more than one Workspace. A credential that belongs to a specific Workspace may omit it; if sent, it must match that Workspace.

## Returns

- `BetaManagedAgentsDeploymentRun object`

  A persistent, append-only record of a single deployment execution. Records session creation success or failure — no session lifecycle tracking.

  - `type: "deployment_run"`

  - `id: string`

    Unique identifier for this run (`drun_...`).

  - `agent: BetaManagedAgentsAgentReference`

    Snapshot of the agent at fire time. Always fully resolved — deployments pin agent + version.

    - `type: "agent"`

    - `id: string`

    - `version: number`

      format: int32

  - `created_at: string`

    Time this run record was persisted.

    format: date-time

  - `deployment_id: string`

    ID of the deployment that produced this run.

  - `error: BetaManagedAgentsEnvironmentArchivedRunErrorObject or BetaManagedAgentsAgentArchivedRunErrorObject or BetaManagedAgentsEnvironmentNotFoundRunErrorObject or 13 more or null`

    Populated on creation failure. Null on success. Exactly one of `session_id` or `error` is non-null.

    - `BetaManagedAgentsEnvironmentArchivedRunErrorObject object`

      The deployment's environment was archived.

      - `type: "environment_archived_error"`

      - `message: string`

        Human-readable error description.

    - `BetaManagedAgentsAgentArchivedRunErrorObject object`

      The deployment's agent was archived.

      - `type: "agent_archived_error"`

      - `message: string`

        Human-readable error description.

    - `BetaManagedAgentsEnvironmentNotFoundRunErrorObject object`

      The deployment's environment no longer exists.

      - `type: "environment_not_found_error"`

      - `message: string`

        Human-readable error description.

    - `BetaManagedAgentsVaultNotFoundRunErrorObject object`

      A vault referenced by the deployment no longer exists.

      - `type: "vault_not_found_error"`

      - `message: string`

        Human-readable error description.

    - `BetaManagedAgentsVaultArchivedRunErrorObject object`

      A vault referenced by the deployment is archived.

      - `type: "vault_archived_error"`

      - `message: string`

        Human-readable error description.

    - `BetaManagedAgentsFileNotFoundRunErrorObject object`

      A file resource referenced by the deployment no longer exists.

      - `type: "file_not_found_error"`

      - `message: string`

        Human-readable error description.

    - `BetaManagedAgentsMemoryStoreArchivedRunErrorObject object`

      A memory store referenced by the deployment is archived.

      - `type: "memory_store_archived_error"`

      - `message: string`

        Human-readable error description.

    - `BetaManagedAgentsSkillNotFoundRunErrorObject object`

      A skill referenced by the deployment's agent no longer exists.

      - `type: "skill_not_found_error"`

      - `message: string`

        Human-readable error description.

    - `BetaManagedAgentsSessionResourceNotFoundRunErrorObject object`

      A referenced resource no longer exists and its kind was not reported.

      - `type: "session_resource_not_found_error"`

      - `message: string`

        Human-readable error description.

    - `BetaManagedAgentsWorkspaceArchivedRunErrorObject object`

      The deployment's workspace was archived.

      - `type: "workspace_archived_error"`

      - `message: string`

        Human-readable error description.

    - `BetaManagedAgentsOrganizationDisabledRunErrorObject object`

      The deployment's organization is disabled.

      - `type: "organization_disabled_error"`

      - `message: string`

        Human-readable error description.

    - `BetaManagedAgentsSessionRateLimitedRunErrorObject object`

      Session creation was rejected due to rate limiting. The schedule keeps firing; subsequent runs may succeed.

      - `type: "session_rate_limited_error"`

      - `message: string`

        Human-readable error description.

    - `BetaManagedAgentsSessionCreationRejectedRunErrorObject object`

      The session create request was rejected with a non-retryable validation error.

      - `type: "session_creation_rejected_error"`

      - `message: string`

        Human-readable error description.

    - `BetaManagedAgentsUnknownRunErrorObject object`

      An unknown or unexpected error caused the run to fail. A fallback variant; clients that do not recognize a new error type can match on message alone.

      - `type: "unknown_error"`

      - `message: string`

        Human-readable error description.

    - `BetaManagedAgentsSelfHostedResourcesUnsupportedRunErrorObject object`

      The deployment configures resources, but its environment is self-hosted and cannot mount them.

      - `type: "self_hosted_resources_unsupported_error"`

      - `message: string`

        Human-readable error description.

    - `BetaManagedAgentsMCPEgressBlockedRunErrorObject object`

      An MCP server host used by the deployment's agent is blocked by the environment's network policy.

      - `type: "mcp_egress_blocked_error"`

      - `message: string`

        Human-readable error description.

  - `session_id: string or null`

    Populated on success. Null on creation failure. Exactly one of `session_id` or `error` is non-null.

  - `trigger_context: BetaManagedAgentsTriggerContext`

    What triggered this run and trigger-specific metadata.

    - `BetaManagedAgentsScheduleTriggerContext object`

      The run was fired by the deployment's cron schedule.

      - `type: "schedule"`

      - `scheduled_at: string`

        The UTC instant at which the cron expression matched in the configured timezone, before jitter is applied. At most one run is recorded per (`deployment_id`, `scheduled_at`) pair.

        format: date-time

    - `BetaManagedAgentsManualTriggerContext object`

      The run was started manually by creating a session directly against the deployment.

      - `type: "manual"`

## Example

```bash
curl https://api.anthropic.com/v1/deployment_runs/$DEPLOYMENT_RUN_ID \
    -H 'anthropic-version: 2026-10-21' \
    -H 'anthropic-beta: managed-agents-2026-04-01' \
    -H "Authorization: Bearer $ANTHROPIC_API_KEY"
```

### Response (200)

```json
{
  "id": "id",
  "agent": {
    "id": "agent_011CZkYqphY8vELVzwCUpqiQ",
    "type": "agent",
    "version": 1
  },
  "created_at": "2019-12-27T18:11:19.117Z",
  "deployment_id": "deployment_id",
  "error": {
    "message": "message",
    "type": "environment_archived_error"
  },
  "session_id": "session_id",
  "trigger_context": {
    "scheduled_at": "2019-12-27T18:11:19.117Z",
    "type": "schedule"
  },
  "type": "deployment_run"
}
```

## Example (Claude Platform on AWS)

```bash
curl https://aws-external-anthropic.$AWS_REGION.api.aws/v1/deployment_runs/$DEPLOYMENT_RUN_ID \
    -H 'anthropic-version: 2026-10-21' \
    -H 'anthropic-beta: managed-agents-2026-04-01' \
    --aws-sigv4 "aws:amz:$AWS_REGION:aws-external-anthropic" \
    --user "$AWS_ACCESS_KEY_ID:$AWS_SECRET_ACCESS_KEY" \
    -H "x-amz-security-token: $AWS_SESSION_TOKEN" \
    -H "anthropic-workspace-id: $ANTHROPIC_AWS_WORKSPACE_ID"
```

## Example (Google Cloud, Anthropic managed)

```bash
curl https://claude.googleapis.com/v1/projects/$ANTHROPIC_GOOGLE_CLOUD_PROJECT/locations/global/workspaces/$ANTHROPIC_GOOGLE_CLOUD_WORKSPACE_ID/invoke/v1/deployment_runs/$DEPLOYMENT_RUN_ID \
    -H 'anthropic-version: 2026-10-21' \
    -H 'anthropic-beta: managed-agents-2026-04-01' \
    -H "Authorization: Bearer $(gcloud auth application-default print-access-token)"
```