---
title: Get Eligibility List
url: https://platform.claude.com/docs/en/api/beta/user_profiles/eligibility_lists/retrieve
---

# Get Eligibility List

**GET** `/v1/user_profiles/eligibility_lists/{eligibility_list_id}`

Read one version of an eligibility list. Only platforms that Anthropic has approved for this can call it.

## Path parameters

- `eligibility_list_id: string`

  The ID of the version to read (`elst_...`).

## Headers

- `"anthropic-version": optional string`

  The version of the Claude API you want to use.

  Read more about versioning and our version history [here](https://platform.claude.com/docs/en/api/versioning?sdk=http).

- `"anthropic-beta": optional array of AnthropicBeta`

  This endpoint is in beta: requests must send `platform-efs-attestation-2026-11-05` in this header.

  - `string`

  - `"computer-use-2024-10-22"`

  - `"computer-use-2025-01-24"`

  - `"output-128k-2025-02-19"`

  - `"mcp-client-2025-04-04"`

  - `"mcp-client-2025-11-20"`

  - `"dev-full-thinking-2025-05-14"`

  - `"interleaved-thinking-2025-05-14"`

  - `"code-execution-2025-05-22"`

  - `"context-1m-2025-08-07"`

  - `"context-management-2025-06-27"`

  - `"model-context-window-exceeded-2025-08-26"`

  - `"fast-mode-2026-02-01"`

  - `"output-300k-2026-03-24"`

  - `"user-profiles-2026-03-24"`

  - `"user-profiles-2026-08-18"`

  - `"user-profiles-2026-09-04"`

  - `"advisor-tool-2026-03-01"`

  - `"managed-agents-2026-04-01"`

  - `"dreaming-2026-04-21"`

  - `"thinking-token-count-2026-05-13"`

  - `"server-side-fallback-2026-06-01"`

  - `"server-side-fallback-2026-07-01"`

  - `"fallback-credit-2026-06-01"`

  - `"fallback-credit-2026-07-01"`

  - `"agent-memory-2026-07-22"`

  - `"mid-conversation-tool-changes-2026-07-01"`

  - `"compact-2026-01-12"`

  - `"computer-use-2025-11-24"`

  - `"mcp-tunnels-2026-06-22"`

  - `"structured-outputs-2025-11-13"`

  - `"task-budgets-2026-03-13"`

  - `"thinking-display-updates-2026-08-18"`

  - `"mid-conversation-output-config-2026-07-01"`

  - `"thinking-binding-controls-2026-08-01"`

  - `"mid-conversation-system-clear-at-2026-08-21"`

  - `"compact-2026-09-04"`

  - `"inline-tools-2026-09-15"`

  - `"mcp-client-2026-09-15"`

  - `"ce-plugins-2026-09-01"`

  - `"spend-limit-reads-2026-09-26"`

  - `"telemetry-destinations-2026-08-11"`

  - `"webhooks-2026-10-07"`

  - `"admin-user-sign-out-2026-10-08"`

  - `"message-threads-2026-08-12"`

  - `"analytics-usage-cost-2026-08-24"`

  - `"experimental-claude-tag-2026-10-21"`

  - `"admin-ip-allowlist-2026-10-22"`

  - `"ce-claude-code-managed-settings-2026-10-06"`

  - `"ce-connectors-2026-09-16"`

  - `"ce-project-tags-2026-10-09"`

  - `"efs-2026-10-01"`

  - `"google-managed-data-controls-2026-09-01"`

  - `"mcp-client-2026-11-21"`

  - `"platform-efs-attestation-2026-11-05"`

  - `"resumption-2026-10-08"`

  - `"thinking-display-titles-2026-12-01"`

  - `"user-profiles-billing-2026-10-01"`

- `"anthropic-workspace-id": optional string`

  Optional header to select the Workspace for this request. The value is a Workspace ID (for example, `wrkspc_011CZkZaBF1tNoB5wlCeusgy`).

  Only needed for credentials that can act on more than one Workspace. A credential that belongs to a specific Workspace may omit it; if sent, it must match that Workspace.

## Returns

- `BetaEligibilityList object`

  One version of an eligibility list: the organizations that Anthropic has determined meet the definition in one of its policies. Each version is complete, is one file, and never changes.

  - `type: "eligibility_list"`

    Object type. Always `eligibility_list`.

  - `id: string`

    Unique identifier for this version, prefixed `elst_`. Each version of a list has a new one.

  - `created_at: string`

    When Anthropic published this version, in RFC 3339 format.

    format: date-time

  - `file: BetaEligibilityListFile`

    The length and hash of this version's file, for checking a downloaded copy.

    - `sha256: string`

      The SHA-256 of the file's bytes, as 64 lowercase hexadecimal characters.

    - `size_bytes: number`

      The file's length in bytes.

      format: int32

  - `policy: string`

    The policy attestation key that names this version's list.

## Errors

Any method can also return the general [HTTP errors](https://platform.claude.com/docs/en/api/errors?sdk=http).

Each code below is the value of `error.details.error_code` in the response body.

- `eligibility_list_not_found` (HTTP status 404)

  No version of an eligibility list that the organization can read has this ID.

- `authorization_check_unavailable` (HTTP status 503)

  One of the organization's approvals from Anthropic could not be read right now, so nothing was done. Retry, after the `Retry-After` delay if the response gives one.

## Example

```bash
curl https://api.anthropic.com/v1/user_profiles/eligibility_lists/$ELIGIBILITY_LIST_ID \
    -H 'anthropic-version: 2026-10-21' \
    -H 'anthropic-beta: platform-efs-attestation-2026-11-05' \
    -H "Authorization: Bearer $ANTHROPIC_API_KEY"
```

### Response (200)

```json
{
  "id": "elst_011CZkZEw1jJdr7oATSiWoB2",
  "created_at": "2026-11-20T17:00:00Z",
  "file": {
    "sha256": "9f86d081884c7d659a2feaa0c55ad015a3bf4f1b2b0b822cd15d6c15b0f00a08",
    "size_bytes": 5641440
  },
  "policy": "efs_edc_20261119",
  "type": "eligibility_list"
}
```

## Example (Claude Platform on AWS)

```bash
curl https://aws-external-anthropic.$AWS_REGION.api.aws/v1/user_profiles/eligibility_lists/$ELIGIBILITY_LIST_ID \
    -H 'anthropic-version: 2026-10-21' \
    -H 'anthropic-beta: platform-efs-attestation-2026-11-05' \
    --aws-sigv4 "aws:amz:$AWS_REGION:aws-external-anthropic" \
    --user "$AWS_ACCESS_KEY_ID:$AWS_SECRET_ACCESS_KEY" \
    -H "x-amz-security-token: $AWS_SESSION_TOKEN" \
    -H "anthropic-workspace-id: $ANTHROPIC_AWS_WORKSPACE_ID"
```

## Example (Google Cloud, Anthropic managed)

```bash
curl https://claude.googleapis.com/v1/projects/$ANTHROPIC_GOOGLE_CLOUD_PROJECT/locations/global/claudeOrganization/invoke/v1/user_profiles/eligibility_lists/$ELIGIBILITY_LIST_ID \
    -H 'anthropic-version: 2026-10-21' \
    -H 'anthropic-beta: platform-efs-attestation-2026-11-05' \
    -H "Authorization: Bearer $(gcloud auth application-default print-access-token)"
```