---
title: Get Environment
url: https://platform.claude.com/docs/en/api/beta/environments/retrieve
---

# Get Environment

**GET** `/v1/environments/{environment_id}`

Retrieve a specific environment by ID.

## Path parameters

- `environment_id: string`

## Headers

- `"anthropic-version": optional string`

  The version of the Claude API you want to use.

  Read more about versioning and our version history [here](https://platform.claude.com/docs/en/api/versioning?sdk=http).

- `"anthropic-beta": optional array of AnthropicBeta`

  Optional header to specify the beta version(s) you want to use.

  - `string`

  - `"computer-use-2024-10-22"`

  - `"computer-use-2025-01-24"`

  - `"output-128k-2025-02-19"`

  - `"mcp-client-2025-04-04"`

  - `"mcp-client-2025-11-20"`

  - `"dev-full-thinking-2025-05-14"`

  - `"interleaved-thinking-2025-05-14"`

  - `"code-execution-2025-05-22"`

  - `"context-1m-2025-08-07"`

  - `"context-management-2025-06-27"`

  - `"model-context-window-exceeded-2025-08-26"`

  - `"fast-mode-2026-02-01"`

  - `"output-300k-2026-03-24"`

  - `"user-profiles-2026-03-24"`

  - `"user-profiles-2026-08-18"`

  - `"user-profiles-2026-09-04"`

  - `"advisor-tool-2026-03-01"`

  - `"managed-agents-2026-04-01"`

  - `"dreaming-2026-04-21"`

  - `"thinking-token-count-2026-05-13"`

  - `"server-side-fallback-2026-06-01"`

  - `"server-side-fallback-2026-07-01"`

  - `"fallback-credit-2026-06-01"`

  - `"fallback-credit-2026-07-01"`

  - `"agent-memory-2026-07-22"`

  - `"mid-conversation-tool-changes-2026-07-01"`

  - `"compact-2026-01-12"`

  - `"computer-use-2025-11-24"`

  - `"mcp-tunnels-2026-06-22"`

  - `"structured-outputs-2025-11-13"`

  - `"task-budgets-2026-03-13"`

  - `"thinking-display-updates-2026-08-18"`

  - `"mid-conversation-output-config-2026-07-01"`

  - `"thinking-binding-controls-2026-08-01"`

  - `"mid-conversation-system-clear-at-2026-08-21"`

  - `"compact-2026-09-04"`

  - `"inline-tools-2026-09-15"`

  - `"mcp-client-2026-09-15"`

  - `"ce-plugins-2026-09-01"`

  - `"spend-limit-reads-2026-09-26"`

  - `"telemetry-destinations-2026-08-11"`

  - `"webhooks-2026-10-07"`

  - `"admin-user-sign-out-2026-10-08"`

  - `"message-threads-2026-08-12"`

  - `"analytics-usage-cost-2026-08-24"`

  - `"experimental-claude-tag-2026-10-21"`

  - `"admin-ip-allowlist-2026-10-22"`

  - `"ce-claude-code-managed-settings-2026-10-06"`

  - `"ce-connectors-2026-09-16"`

  - `"ce-project-tags-2026-10-09"`

  - `"efs-2026-10-01"`

  - `"google-managed-data-controls-2026-09-01"`

  - `"mcp-client-2026-11-21"`

  - `"platform-efs-attestation-2026-11-05"`

  - `"resumption-2026-10-08"`

  - `"thinking-display-titles-2026-12-01"`

  - `"user-profiles-billing-2026-10-01"`

- `"anthropic-workspace-id": optional string`

  Optional header to select the Workspace for this request. The value is a Workspace ID (for example, `wrkspc_011CZkZaBF1tNoB5wlCeusgy`).

  Only needed for credentials that can act on more than one Workspace. A credential that belongs to a specific Workspace may omit it; if sent, it must match that Workspace.

## Returns

- `BetaEnvironment object`

  Unified Environment resource for both cloud and self-hosted environments.

  - `type: "environment"`

    The type of object (always 'environment')

    default: environment

  - `id: string`

    Environment identifier (e.g., 'env_...')

  - `archived_at: string or null`

    RFC 3339 timestamp when environment was archived, or null if not archived

  - `config: BetaCloudConfig or BetaSelfHostedConfig`

    Environment configuration (either Anthropic Cloud or self-hosted)

    - `BetaCloudConfig object`

      `cloud` environment configuration.

      - `type: "cloud"`

        Environment type

      - `networking: BetaUnrestrictedNetwork or BetaLimitedNetwork`

        Network configuration policy.

        - `BetaUnrestrictedNetwork object`

          Unrestricted network access.

          - `type: "unrestricted"`

            Network policy type

        - `BetaLimitedNetwork object`

          Limited network access.

          - `type: "limited"`

            Network policy type

          - `allow_mcp_servers: boolean`

            Permits outbound access to MCP server endpoints configured on the agent, beyond those listed in the `allowed_hosts` array.

          - `allow_package_managers: boolean`

            Permits outbound access to public package registries (PyPI, npm, etc.) beyond those listed in the `allowed_hosts` array.

          - `allowed_hosts: array of string`

            Specifies domains the container can reach.

      - `packages: BetaPackages`

        Package manager configuration.

        - `type: optional "packages"`

          Package configuration type

          default: packages

        - `apt: array of string`

          Ubuntu/Debian packages to install

        - `cargo: array of string`

          Rust packages to install

        - `gem: array of string`

          Ruby packages to install

        - `go: array of string`

          Go packages to install

        - `npm: array of string`

          Node.js packages to install

        - `pip: array of string`

          Python packages to install

    - `BetaSelfHostedConfig object`

      Configuration for self-hosted environments.

      - `type: "self_hosted"`

        Environment type

  - `created_at: string`

    RFC 3339 timestamp when environment was created

  - `description: string or null`

    User-provided description for the environment; null when unset

  - `metadata: map[string]`

    User-provided metadata key-value pairs

  - `name: string`

    Human-readable name for the environment

  - `updated_at: string`

    RFC 3339 timestamp when environment was last updated

  - `scope: optional "organization" or "account"`

    The visibility scope for this environment. 'organization' means visible to all accounts. 'account' means visible only to the owning account.

    - `"organization"`

    - `"account"`

## Errors

Any method can also return the general [HTTP errors](https://platform.claude.com/docs/en/api/errors?sdk=http).

Each code below is the value of `error.details.error_code` in the response body.

- `claude_code_key_creator_not_member` (HTTP status 400)

  The API key belongs to the Claude Code workspace, and the user who created it is no longer a member of the organization or of that workspace.

- `organization_on_hold` (HTTP status 400)

  Anthropic has disabled the organization for trust and safety reasons. An organization disabled for any other reason, such as billing, does not get this code. `appeal_url`, when present, is where the organization can appeal.

## Example

```bash
curl https://api.anthropic.com/v1/environments/$ENVIRONMENT_ID \
    -H 'anthropic-version: 2026-10-21' \
    -H 'anthropic-beta: managed-agents-2026-04-01' \
    -H "Authorization: Bearer $ANTHROPIC_API_KEY"
```

### Response (200)

```json
{
  "id": "env_011CZkZ9X2dpNyB7HsEFoRfW",
  "archived_at": null,
  "config": {
    "networking": {
      "allow_mcp_servers": false,
      "allow_package_managers": true,
      "allowed_hosts": [
        "api.example.com"
      ],
      "type": "limited"
    },
    "packages": {
      "apt": [],
      "cargo": [],
      "gem": [],
      "go": [],
      "npm": [],
      "pip": [
        "pandas",
        "numpy"
      ],
      "type": "packages"
    },
    "type": "cloud"
  },
  "created_at": "2026-03-15T10:00:00Z",
  "description": "Python environment with data-analysis packages.",
  "metadata": {},
  "name": "python-data-analysis",
  "type": "environment",
  "updated_at": "2026-03-15T10:00:00Z",
  "scope": "organization"
}
```

## Example (Claude Platform on AWS)

```bash
curl https://aws-external-anthropic.$AWS_REGION.api.aws/v1/environments/$ENVIRONMENT_ID \
    -H 'anthropic-version: 2026-10-21' \
    -H 'anthropic-beta: managed-agents-2026-04-01' \
    --aws-sigv4 "aws:amz:$AWS_REGION:aws-external-anthropic" \
    --user "$AWS_ACCESS_KEY_ID:$AWS_SECRET_ACCESS_KEY" \
    -H "x-amz-security-token: $AWS_SESSION_TOKEN" \
    -H "anthropic-workspace-id: $ANTHROPIC_AWS_WORKSPACE_ID"
```

## Example (Google Cloud, Anthropic managed)

```bash
curl https://claude.googleapis.com/v1/projects/$ANTHROPIC_GOOGLE_CLOUD_PROJECT/locations/global/workspaces/$ANTHROPIC_GOOGLE_CLOUD_WORKSPACE_ID/invoke/v1/environments/$ENVIRONMENT_ID \
    -H 'anthropic-version: 2026-10-21' \
    -H 'anthropic-beta: managed-agents-2026-04-01' \
    -H "Authorization: Bearer $(gcloud auth application-default print-access-token)"
```