---
title: Get External Key
url: https://platform.claude.com/docs/en/api/beta/organization/external_keys/retrieve
---

# Get External Key

**GET** `/v1/organizations/external_keys/{external_key_id}`

Retrieve a single external key config in the caller's organization by ID.

## Path parameters

- `external_key_id: string`

  ID of the External Key.

  maxLength: 2048

## Headers

- `"anthropic-version": optional string`

  The version of the Claude API you want to use.

  Read more about versioning and our version history [here](https://platform.claude.com/docs/en/api/versioning?sdk=http).

## Returns

- `BetaExternalKey object`

  CMEK external key config belonging to the caller's organization.

  Configs are organization-scoped. Workspaces attach to a config; once any
  workspace references it, the provider fields become effectively immutable
  (existing encrypted data needs the config for decrypt).

  - `type: "external_key"`

    default: external_key

  - `id: string`

    Identifier of the external key config: a tagged ID prefixed `ekey_`, or, on Claude Platform on AWS, an AWS KMS key's ARN.

  - `attachment: BetaExternalKeyAttachedAttachment or BetaExternalKeyUnattachedAttachment`

    Whether any workspace uses this config to encrypt its data — counting live and archived workspaces (an archived workspace's data remains encrypted under the config), excluding deleted ones. Only an attached config is used by the encryption path; an `unattached` config is inert and can be deleted.

    - `BetaExternalKeyAttachedAttachment object`

      - `type: "attached"`

        default: attached

    - `BetaExternalKeyUnattachedAttachment object`

      - `type: "unattached"`

        default: unattached

  - `created_at: string`

    format: date-time

  - `display_name: string or null`

    Human-friendly display name. Null if none was set.

  - `geo: string`

    Data residency geo. Selects the region this key is used in.

  - `provider_config: BetaAWSExternalKeyConfig or BetaGCPExternalKeyConfig or BetaAzureExternalKeyConfig`

    KMS provider identity and auth coordinates.

    - `BetaAWSExternalKeyConfig object`

      - `type: "aws"`

      - `kms_arn: string`

        Full ARN of the AWS KMS key. On Claude Platform on AWS, alias ARNs are rejected, and your organization's own key must be a single-Region key.

        maxLength: 2048

      - `region: optional string or null`

        AWS region. Derived from `kms_arn` if omitted.

      - `role_arn: optional string or null`

        **Deprecated**: Leave this field out.

        IAM role ARN. This field is ignored.

    - `BetaGCPExternalKeyConfig object`

      - `type: "gcp"`

      - `key_name: string`

        Full resource name of the Cloud KMS key.

    - `BetaAzureExternalKeyConfig object`

      - `type: "azure"`

      - `key_name: string`

        Name of the key within the vault.

      - `tenant_id: string`

        Azure AD tenant ID.

      - `vault_uri: string`

        Key Vault data-plane URI — `https://{vault-name}.vault.azure.net` or `https://{hsm-name}.managedhsm.azure.net`.

      - `client_id: optional string or null`

        Azure AD application (client) ID. Omit to use Anthropic's multitenant app. Provide only if using a single-tenant app registration in the customer's directory.

  - `updated_at: string`

    format: date-time

  - `user_profile_id: string or null`

    ID of the user profile the key is bound to, or null if the key is not bound to one. A key bound to a user profile can only be attached to a Workspace that has the same user profile. A key that isn't bound can only be attached to a Workspace that has no user profile.

## Example

```bash
curl https://api.anthropic.com/v1/organizations/external_keys/$EXTERNAL_KEY_ID \
    -H 'anthropic-version: 2026-10-21' \
    -H "Authorization: Bearer $ANTHROPIC_API_KEY"
```

### Response (200)

```json
{
  "id": "ekey_01SDCCSbTxrXDpWc1phhtcfK",
  "attachment": {
    "type": "attached"
  },
  "created_at": "2024-10-30T23:58:27.427722Z",
  "display_name": "prod-us-key",
  "geo": "us",
  "provider_config": {
    "kms_arn": "arn:aws:kms:us-east-1:111122223333:key/abcd1234-5678-90ab-cdef-000011112222",
    "type": "aws",
    "region": "us-east-1",
    "role_arn": "arn:aws:iam::111122223333:role/anthropic-cmek"
  },
  "type": "external_key",
  "updated_at": "2024-10-30T23:58:27.427722Z",
  "user_profile_id": "uprof_01SDCCSbTxrXDpWc1phhtcfK"
}
```

## Example (Claude Platform on AWS)

```bash
curl https://aws-external-anthropic.$AWS_REGION.api.aws/v1/organizations/external_keys/$EXTERNAL_KEY_ID \
    -H 'anthropic-version: 2026-10-21' \
    --aws-sigv4 "aws:amz:$AWS_REGION:aws-external-anthropic" \
    --user "$AWS_ACCESS_KEY_ID:$AWS_SECRET_ACCESS_KEY" \
    -H "x-amz-security-token: $AWS_SESSION_TOKEN" \
    -H "anthropic-workspace-id: $ANTHROPIC_AWS_WORKSPACE_ID"
```

## Example (Google Cloud, Anthropic managed)

```bash
curl https://claude.googleapis.com/v1/projects/$ANTHROPIC_GOOGLE_CLOUD_PROJECT/locations/global/claudeOrganization/invoke/v1/organizations/external_keys/$EXTERNAL_KEY_ID \
    -H 'anthropic-version: 2026-10-21' \
    -H "Authorization: Bearer $(gcloud auth application-default print-access-token)"
```