---
title: Get External Storage
url: https://platform.claude.com/docs/en/api/beta/organization/external_storage/retrieve
---

# Get External Storage

**GET** `/v1/organizations/external_storage/{external_storage_id}`

Get one External Storage in the organization.

## Path parameters

- `external_storage_id: string`

  The External Storage ID, which starts with `estrg_`. Through Claude Platform on AWS, storage whose `provider_config.type` is `aws` has its bucket ARN as its ID instead: `arn:<partition>:s3:::<bucket_name>`, where `<partition>` is the partition of the bucket's region.

## Headers

- `"anthropic-version": optional string`

  The version of the Claude API you want to use.

  Read more about versioning and our version history [here](https://platform.claude.com/docs/en/api/versioning?sdk=http).

- `"anthropic-beta": array of AnthropicBeta`

  This endpoint is in beta: requests must send `efs-2026-10-01` in this header.

  - `string`

  - `"computer-use-2024-10-22"`

  - `"computer-use-2025-01-24"`

  - `"output-128k-2025-02-19"`

  - `"mcp-client-2025-04-04"`

  - `"mcp-client-2025-11-20"`

  - `"dev-full-thinking-2025-05-14"`

  - `"interleaved-thinking-2025-05-14"`

  - `"code-execution-2025-05-22"`

  - `"context-1m-2025-08-07"`

  - `"context-management-2025-06-27"`

  - `"model-context-window-exceeded-2025-08-26"`

  - `"fast-mode-2026-02-01"`

  - `"output-300k-2026-03-24"`

  - `"user-profiles-2026-03-24"`

  - `"user-profiles-2026-08-18"`

  - `"user-profiles-2026-09-04"`

  - `"advisor-tool-2026-03-01"`

  - `"managed-agents-2026-04-01"`

  - `"dreaming-2026-04-21"`

  - `"thinking-token-count-2026-05-13"`

  - `"server-side-fallback-2026-06-01"`

  - `"server-side-fallback-2026-07-01"`

  - `"fallback-credit-2026-06-01"`

  - `"fallback-credit-2026-07-01"`

  - `"agent-memory-2026-07-22"`

  - `"mid-conversation-tool-changes-2026-07-01"`

  - `"compact-2026-01-12"`

  - `"computer-use-2025-11-24"`

  - `"mcp-tunnels-2026-06-22"`

  - `"structured-outputs-2025-11-13"`

  - `"task-budgets-2026-03-13"`

  - `"thinking-display-updates-2026-08-18"`

  - `"mid-conversation-output-config-2026-07-01"`

  - `"thinking-binding-controls-2026-08-01"`

  - `"mid-conversation-system-clear-at-2026-08-21"`

  - `"compact-2026-09-04"`

  - `"inline-tools-2026-09-15"`

  - `"mcp-client-2026-09-15"`

  - `"ce-plugins-2026-09-01"`

  - `"spend-limit-reads-2026-09-26"`

  - `"telemetry-destinations-2026-08-11"`

  - `"webhooks-2026-10-07"`

  - `"admin-user-sign-out-2026-10-08"`

  - `"message-threads-2026-08-12"`

  - `"analytics-usage-cost-2026-08-24"`

  - `"experimental-claude-tag-2026-10-21"`

  - `"admin-ip-allowlist-2026-10-22"`

  - `"ce-claude-code-managed-settings-2026-10-06"`

  - `"ce-connectors-2026-09-16"`

  - `"ce-project-tags-2026-10-09"`

  - `"efs-2026-10-01"`

  - `"google-managed-data-controls-2026-09-01"`

  - `"mcp-client-2026-11-21"`

  - `"platform-efs-attestation-2026-11-05"`

  - `"resumption-2026-10-08"`

  - `"thinking-display-titles-2026-12-01"`

  - `"user-profiles-billing-2026-10-01"`

## Returns

- `BetaExternalStorage object`

  A storage bucket in the organization's own cloud account. Anthropic writes
  inference data to it from each Workspace it is attached to.

  - `type: "external_storage"`

    default: external_storage

  - `id: string`

    The External Storage ID, which starts with `estrg_`. Through Claude Platform on AWS, storage whose `provider_config.type` is `aws` has its bucket ARN as its ID instead: `arn:<partition>:s3:::<bucket_name>`, where `<partition>` is the partition of the bucket's region.

  - `created_at: string`

    format: date-time

  - `display_name: string or null`

    Human-friendly display name. Null if none was set.

  - `provider_config: BetaAWSExternalStorageConfig or BetaGCPExternalStorageConfig`

    - `BetaAWSExternalStorageConfig object`

      An Amazon S3 bucket.

      - `type: "aws"`

        default: aws

      - `account_id: string`

        12-digit ID of the AWS account that owns the bucket.

      - `bucket_name: string`

        The bucket's name, without `s3://`.

      - `region: string`

        The bucket's AWS region.

    - `BetaGCPExternalStorageConfig object`

      A Google Cloud Storage bucket.

      - `type: "gcp"`

        default: gcp

      - `bucket_name: string`

        The bucket's name, without `gs://`.

      - `project_number: string`

        Number of the Google Cloud project that holds the bucket.

      - `region: string`

        The bucket's Google Cloud region.

  - `setup_template_version: string or null`

    The version of Anthropic's setup template whose IAM role names this storage was found to use at activation. Null if no version was recorded, as for storage not yet activated or not on S3.

  - `status: BetaPendingConfigurationExternalStorageStatus or BetaAvailableExternalStorageStatus or BetaActiveExternalStorageStatus or BetaDrainingExternalStorageStatus`

    - `BetaPendingConfigurationExternalStorageStatus object`

      The storage isn't verified yet.

      - `type: "pending_configuration"`

        default: pending_configuration

    - `BetaAvailableExternalStorageStatus object`

      The storage is verified, no Workspace has it attached, and Anthropic doesn't use
      the bucket.

      - `type: "available"`

        default: available

      - `healthy: boolean`

        Whether the bucket passed its latest recorded check. It can stay `true` after the bucket stops working, so don't use it for monitoring.

      - `last_checked_at: string`

        When the bucket's latest recorded check ran, in RFC 3339.

        format: date-time

    - `BetaActiveExternalStorageStatus object`

      At least one Workspace has the storage attached.

      - `type: "active"`

        default: active

      - `healthy: boolean`

        Whether the bucket passed its latest recorded check. It can stay `true` after the bucket stops working, so don't use it for monitoring.

      - `last_checked_at: string`

        When the bucket's latest recorded check ran, in RFC 3339.

        format: date-time

    - `BetaDrainingExternalStorageStatus object`

      No Workspace has the storage attached. A Workspace can attach it again, unless
      `removal_started` is true.

      - `type: "draining"`

        default: draining

      - `healthy: boolean`

        Whether the bucket passed its latest recorded check. It can stay `true` after the bucket stops working, so don't use it for monitoring.

      - `last_checked_at: string`

        When the bucket's latest recorded check ran, in RFC 3339.

        format: date-time

      - `removal_started: boolean`

        True once a delete has started removing this storage, which can't be undone. It then can't be attached, and another delete finishes the removal.

        default: false

  - `updated_at: string`

    format: date-time

  - `user_profile_id: string or null`

    The user profile the storage is bound to, or null.

## Errors

Any method can also return the general [HTTP errors](https://platform.claude.com/docs/en/api/errors?sdk=http).

Each code below is the value of `error.details.error_code` in the response body.

- `invalid_storage_arn` (HTTP status 400)

  On Claude Platform on AWS, the External Storage ID in the request is neither a bucket ARN nor an `estrg_` ID, or is the `estrg_` ID of AWS storage. Name AWS storage by its bucket ARN, `arn:<partition>:s3:::<bucket_name>`, which responses return as its `id`.

## Example

```bash
curl https://api.anthropic.com/v1/organizations/external_storage/$EXTERNAL_STORAGE_ID \
    -H 'anthropic-version: 2026-10-21' \
    -H 'anthropic-beta: efs-2026-10-01' \
    -H "Authorization: Bearer $ANTHROPIC_API_KEY"
```

### Response (200)

```json
{
  "id": "estrg_01SDCCSbTxrXDpWc1phhtcfK",
  "created_at": "2024-10-30T23:58:27.427722Z",
  "display_name": "display_name",
  "provider_config": {
    "account_id": "111122223333",
    "bucket_name": "acme-safety-retention",
    "region": "us-east-1",
    "type": "aws"
  },
  "setup_template_version": "2",
  "status": {
    "type": "pending_configuration"
  },
  "type": "external_storage",
  "updated_at": "2024-10-30T23:58:27.427722Z",
  "user_profile_id": "uprof_01SDCCSbTxrXDpWc1phhtcfK"
}
```

## Example (Claude Platform on AWS)

```bash
curl https://aws-external-anthropic.$AWS_REGION.api.aws/v1/organizations/external_storage/$EXTERNAL_STORAGE_ID \
    -H 'anthropic-version: 2026-10-21' \
    -H 'anthropic-beta: efs-2026-10-01' \
    --aws-sigv4 "aws:amz:$AWS_REGION:aws-external-anthropic" \
    --user "$AWS_ACCESS_KEY_ID:$AWS_SECRET_ACCESS_KEY" \
    -H "x-amz-security-token: $AWS_SESSION_TOKEN" \
    -H "anthropic-workspace-id: $ANTHROPIC_AWS_WORKSPACE_ID"
```