---
title: Get Federation Issuer
url: https://platform.claude.com/docs/en/api/beta/organization/federation/issuers/retrieve
---

# Get Federation Issuer

**GET** `/v1/organizations/federation_issuers/{federation_issuer_id}`

**Requires an OAuth access token with the `org:admin` scope**, from `ant auth login --scope org:admin` or a workload identity federation rule; Admin API keys are not accepted. See [Manage WIF with the Admin API](https://platform.claude.com/docs/en/manage-claude/wif-admin-api?sdk=http).

Retrieve a federation issuer by its ID (`fdis_...`).

## Path parameters

- `federation_issuer_id: string`

  ID of the federation issuer.

## Headers

- `"anthropic-version": optional string`

  The version of the Claude API you want to use.

  Read more about versioning and our version history [here](https://platform.claude.com/docs/en/api/versioning?sdk=http).

- `"anthropic-beta": optional array of AnthropicBeta`

  Optional header to specify the beta version(s) you want to use.

  - `string`

  - `"computer-use-2024-10-22"`

  - `"computer-use-2025-01-24"`

  - `"output-128k-2025-02-19"`

  - `"mcp-client-2025-04-04"`

  - `"mcp-client-2025-11-20"`

  - `"dev-full-thinking-2025-05-14"`

  - `"interleaved-thinking-2025-05-14"`

  - `"code-execution-2025-05-22"`

  - `"context-1m-2025-08-07"`

  - `"context-management-2025-06-27"`

  - `"model-context-window-exceeded-2025-08-26"`

  - `"fast-mode-2026-02-01"`

  - `"output-300k-2026-03-24"`

  - `"user-profiles-2026-03-24"`

  - `"user-profiles-2026-08-18"`

  - `"user-profiles-2026-09-04"`

  - `"advisor-tool-2026-03-01"`

  - `"managed-agents-2026-04-01"`

  - `"dreaming-2026-04-21"`

  - `"thinking-token-count-2026-05-13"`

  - `"server-side-fallback-2026-06-01"`

  - `"server-side-fallback-2026-07-01"`

  - `"fallback-credit-2026-06-01"`

  - `"fallback-credit-2026-07-01"`

  - `"agent-memory-2026-07-22"`

  - `"mid-conversation-tool-changes-2026-07-01"`

  - `"compact-2026-01-12"`

  - `"computer-use-2025-11-24"`

  - `"mcp-tunnels-2026-06-22"`

  - `"structured-outputs-2025-11-13"`

  - `"task-budgets-2026-03-13"`

  - `"thinking-display-updates-2026-08-18"`

  - `"mid-conversation-output-config-2026-07-01"`

  - `"thinking-binding-controls-2026-08-01"`

  - `"mid-conversation-system-clear-at-2026-08-21"`

  - `"compact-2026-09-04"`

  - `"inline-tools-2026-09-15"`

  - `"mcp-client-2026-09-15"`

  - `"ce-plugins-2026-09-01"`

  - `"spend-limit-reads-2026-09-26"`

  - `"telemetry-destinations-2026-08-11"`

  - `"webhooks-2026-10-07"`

  - `"admin-user-sign-out-2026-10-08"`

  - `"message-threads-2026-08-12"`

  - `"analytics-usage-cost-2026-08-24"`

  - `"experimental-claude-tag-2026-10-21"`

  - `"admin-ip-allowlist-2026-10-22"`

  - `"ce-claude-code-managed-settings-2026-10-06"`

  - `"ce-connectors-2026-09-16"`

  - `"ce-project-tags-2026-10-09"`

  - `"efs-2026-10-01"`

  - `"google-managed-data-controls-2026-09-01"`

  - `"mcp-client-2026-11-21"`

  - `"platform-efs-attestation-2026-11-05"`

  - `"resumption-2026-10-08"`

  - `"thinking-display-titles-2026-12-01"`

  - `"user-profiles-billing-2026-10-01"`

## Returns

- `BetaFederationIssuer object`

  Registered external OIDC identity provider.

  Records an external IdP the organization trusts for the RFC 7523
  jwt-bearer grant. The `issuer_url` must match the JWT `iss` claim exactly.

  - `type: "federation_issuer"`

    default: federation_issuer

  - `id: string`

    Tagged ID of the federation issuer.

  - `archived_at: string or null`

    If set, all rules referencing this issuer reject token exchange.

    format: date-time

  - `archived_by_actor_id: string or null`

    Tagged ID (`user_`/`svac_`) of the actor that archived this issuer.

  - `check_jti: boolean`

    Whether the jwt-bearer exchange enforces JTI single-use (replay protection) for tokens from this issuer. Applies only to assertions carrying a `jti` claim; tokens without one are accepted without single-use enforcement.

  - `created_at: string`

    When this issuer was created.

    format: date-time

  - `created_by_actor_id: string or null`

    Tagged ID (`user_`/`svac_`) of the actor that created this issuer.

  - `issuer_url: string`

    The `iss` claim value. Incoming JWTs must match exactly.

  - `jwks: BetaJWKSDiscovery or BetaJWKSExplicitURL or BetaJWKSInline`

    How signing keys are obtained for signature verification.

    - `BetaJWKSDiscovery object`

      JWKS via the issuer's OIDC discovery document.

      - `type: "discovery"`

      - `ca_cert_pem: optional string or null`

        Optional custom CA (PEM) for TLS verification of the JWKS fetch.

        maxLength: 8192

      - `discovery_base: optional string or null`

        Set when the discovery URL differs from `issuer_url`.

    - `BetaJWKSExplicitURL object`

      JWKS fetched from a fixed endpoint.

      - `type: "explicit_url"`

      - `url: string`

        JWKS endpoint.

        minLength: 1

      - `ca_cert_pem: optional string or null`

        Optional custom CA (PEM) for TLS verification of the JWKS fetch.

        maxLength: 8192

    - `BetaJWKSInline object`

      JWKS supplied directly; no network fetch.

      - `type: "inline"`

      - `keys: array of map[unknown]`

        Inline JWK objects.

        minItems: 1

  - `jwks_polling_disabled_at: string or null`

    If set, Anthropic's JWKS poller has paused polling for this issuer after repeated fetch failures. Re-enable by sending `jwks_polling_disabled: false` via the issuer update endpoint (POST) once the upstream JWKS endpoint is fixed. You may need a Console session for this if the issuer backs a rule with any scope other than `workspace:developer` or `workspace:inference`. See [Permissions and constraints](https://platform.claude.com/docs/en/manage-claude/wif-admin-api?sdk=http#permissions-and-constraints).

    format: date-time

  - `max_jwt_lifetime_seconds: number`

    Maximum allowed iat→exp spread for assertions from this issuer (1-176400 seconds, i.e. up to 49h). Assertions must carry both `iat` and `exp`; a missing `iat` is rejected.

  - `name: string`

    Admin-chosen slug identifier.

  - `poll_status: BetaFederationIssuerPollStatus or null`

    Live state of Anthropic's JWKS polling for this issuer. Populated on both single-issuer retrieval and list responses, including archived issuers. Typically null for inline-key issuers (no polling), or when poll status is temporarily unavailable or polling has not started yet.

    - `consecutive_failures: number`

      Consecutive fetch failures since the last success.

    - `last_fetched_at: string or null`

      When the last successful fetch completed.

      format: date-time

    - `next_poll_at: string or null`

      When the next fetch is scheduled. Null if paused.

      format: date-time

  - `updated_at: string`

    When this issuer was last updated.

    format: date-time

  - `updated_by_actor_id: string or null`

    Tagged ID (`user_`/`svac_`) of the actor that last updated this issuer.

## Example

```bash
curl https://api.anthropic.com/v1/organizations/federation_issuers/$FEDERATION_ISSUER_ID \
    -H 'anthropic-version: 2026-10-21' \
    -H "Authorization: Bearer $ANTHROPIC_API_KEY"
```

### Response (200)

```json
{
  "id": "fdis_01SDCCSbTxrXDpWc1phhtcfK",
  "archived_at": "2019-12-27T18:11:19.117Z",
  "archived_by_actor_id": "archived_by_actor_id",
  "check_jti": true,
  "created_at": "2024-10-30T23:58:27.427722Z",
  "created_by_actor_id": "created_by_actor_id",
  "issuer_url": "https://token.actions.githubusercontent.com",
  "jwks": {
    "type": "discovery",
    "ca_cert_pem": "ca_cert_pem",
    "discovery_base": "discovery_base"
  },
  "jwks_polling_disabled_at": "2019-12-27T18:11:19.117Z",
  "max_jwt_lifetime_seconds": 0,
  "name": "github-actions",
  "poll_status": {
    "consecutive_failures": 0,
    "last_fetched_at": "2019-12-27T18:11:19.117Z",
    "next_poll_at": "2019-12-27T18:11:19.117Z"
  },
  "type": "federation_issuer",
  "updated_at": "2024-10-30T23:58:27.427722Z",
  "updated_by_actor_id": "updated_by_actor_id"
}
```