---
title: Get Federation Rule
url: https://platform.claude.com/docs/en/api/beta/organization/federation/rules/retrieve
---

# Get Federation Rule

**GET** `/v1/organizations/federation_rules/{federation_rule_id}`

**Requires an OAuth access token with the `org:admin` scope**, from `ant auth login --scope org:admin` or a workload identity federation rule; Admin API keys are not accepted. See [Manage WIF with the Admin API](https://platform.claude.com/docs/en/manage-claude/wif-admin-api?sdk=http).

Retrieve a federation rule by its ID (`fdrl_...`).

## Path parameters

- `federation_rule_id: string`

  ID of the federation rule.

## Headers

- `"anthropic-version": optional string`

  The version of the Claude API you want to use.

  Read more about versioning and our version history [here](https://platform.claude.com/docs/en/api/versioning?sdk=http).

- `"anthropic-beta": optional array of AnthropicBeta`

  Optional header to specify the beta version(s) you want to use.

  - `string`

  - `"computer-use-2024-10-22"`

  - `"computer-use-2025-01-24"`

  - `"output-128k-2025-02-19"`

  - `"mcp-client-2025-04-04"`

  - `"mcp-client-2025-11-20"`

  - `"dev-full-thinking-2025-05-14"`

  - `"interleaved-thinking-2025-05-14"`

  - `"code-execution-2025-05-22"`

  - `"context-1m-2025-08-07"`

  - `"context-management-2025-06-27"`

  - `"model-context-window-exceeded-2025-08-26"`

  - `"fast-mode-2026-02-01"`

  - `"output-300k-2026-03-24"`

  - `"user-profiles-2026-03-24"`

  - `"user-profiles-2026-08-18"`

  - `"user-profiles-2026-09-04"`

  - `"advisor-tool-2026-03-01"`

  - `"managed-agents-2026-04-01"`

  - `"dreaming-2026-04-21"`

  - `"thinking-token-count-2026-05-13"`

  - `"server-side-fallback-2026-06-01"`

  - `"server-side-fallback-2026-07-01"`

  - `"fallback-credit-2026-06-01"`

  - `"fallback-credit-2026-07-01"`

  - `"agent-memory-2026-07-22"`

  - `"mid-conversation-tool-changes-2026-07-01"`

  - `"compact-2026-01-12"`

  - `"computer-use-2025-11-24"`

  - `"mcp-tunnels-2026-06-22"`

  - `"structured-outputs-2025-11-13"`

  - `"task-budgets-2026-03-13"`

  - `"thinking-display-updates-2026-08-18"`

  - `"mid-conversation-output-config-2026-07-01"`

  - `"thinking-binding-controls-2026-08-01"`

  - `"mid-conversation-system-clear-at-2026-08-21"`

  - `"compact-2026-09-04"`

  - `"inline-tools-2026-09-15"`

  - `"mcp-client-2026-09-15"`

  - `"ce-plugins-2026-09-01"`

  - `"spend-limit-reads-2026-09-26"`

  - `"telemetry-destinations-2026-08-11"`

  - `"webhooks-2026-10-07"`

  - `"admin-user-sign-out-2026-10-08"`

  - `"message-threads-2026-08-12"`

  - `"analytics-usage-cost-2026-08-24"`

  - `"experimental-claude-tag-2026-10-21"`

  - `"admin-ip-allowlist-2026-10-22"`

  - `"ce-claude-code-managed-settings-2026-10-06"`

  - `"ce-connectors-2026-09-16"`

  - `"ce-project-tags-2026-10-09"`

  - `"efs-2026-10-01"`

  - `"google-managed-data-controls-2026-09-01"`

  - `"mcp-client-2026-11-21"`

  - `"platform-efs-attestation-2026-11-05"`

  - `"resumption-2026-10-08"`

  - `"thinking-display-titles-2026-12-01"`

  - `"user-profiles-billing-2026-10-01"`

## Returns

- `BetaFederationRule object`

  Authorization rule binding an external OIDC identity to Anthropic.

  Evaluates the match conditions and mints an OAuth access token for the
  resolved target, scoped to a single workspace where the rule is enabled
  (chosen by the caller at exchange time when the rule is enabled for more
  than one). For rules enabled via `workspace_ids` or
  `applies_to_all_workspaces`, the target service account must be a member
  of that workspace (it is implicitly a member of the default workspace);
  rules carrying only the legacy `workspace_id` binding do not enforce
  this.

  - `type: "federation_rule"`

    default: federation_rule

  - `id: string`

    Tagged ID of the federation rule.

  - `applies_to_all_workspaces: boolean`

    When true, this rule is enabled for every workspace in the org (including ones created after the rule). `workspace_ids` is ignored at exchange time.

  - `archived_at: string or null`

    If set, this rule is archived and rejects token exchange.

    format: date-time

  - `archived_by_actor_id: string or null`

    Tagged ID (`user_`/`svac_`) of the actor that archived this rule.

  - `attributes: map[string] or null`

    CEL expressions extracting named values from claims. Not yet supported; always null.

  - `created_at: string`

    When this rule was created.

    format: date-time

  - `created_by_actor_id: string or null`

    Tagged ID (`user_`/`svac_`) of the actor that created this rule.

  - `description: string or null`

    Optional free-text description.

  - `issuer_id: string`

    Tagged ID of the issuer whose tokens this rule accepts.

  - `issuer_name: string or null`

    Issuer's display name at read time.

  - `match: BetaFederationRuleMatch`

    Conditions the verified JWT must satisfy for this rule to apply. All populated matcher fields must pass.

    - `audience: optional string or null`

      Exact match against the `aud` claim (any element if array). When omitted, the JWT's `aud` must still equal Anthropic's expected audience for the issuer; setting this field overrides that default.

      maxLength: 1024

    - `claims: optional map[string] or null`

      Exact-match `{claim: value}` pairs against top-level claims. Only string-valued claims can be matched; use `condition` for non-string claims.

    - `condition: optional string or null`

      CEL expression over claims for logic the structural fields can't express. Must evaluate to a boolean and may reference only the `claims` variable; a constant-true expression (such as `true`) is rejected with 400.

      maxLength: 4096

    - `subject_prefix: optional string or null`

      Match the verified JWT `sub` claim. Exact match unless the value ends with `*`, in which case it is a prefix match. Example: `repo:my-org/my-repo:ref:refs/heads/main`.

      maxLength: 1024

  - `name: string`

    Admin-chosen slug identifier.

  - `oauth_scope: string`

    Space-separated OAuth scopes granted on the minted token.

  - `target: BetaServiceAccountTarget`

    What this rule targets. Check `type` before reading the other fields. Tokens minted via a rule whose target `type` is `service_account` act as that service account.

    - `type: "service_account"`

    - `service_account_id: string`

      Tagged ID of the service account to mint tokens for.

    - `service_account_name: optional string or null`

      Service account's display name at read time. Ignored on writes.

  - `token_lifetime_seconds: number`

    Lifetime in seconds of access tokens minted via this rule. Minted tokens are capped at `max(60, min(this value, 2 × remaining assertion validity))` seconds.

  - `updated_at: string`

    When this rule was last updated.

    format: date-time

  - `updated_by_actor_id: string or null`

    Tagged ID (`user_`/`svac_`) of the actor that last updated this rule.

  - `workspace_id: string or null`

    Legacy single-workspace binding. Prefer `workspace_ids` and the `/federation_rules/{federation_rule_id}/workspaces` sub-resource for managing workspace enablement.

  - `workspace_ids: array of string`

    Tagged IDs of the workspaces this rule is enabled for. May be empty for older rules that only carry the legacy `workspace_id` binding. Ignored at exchange time when `applies_to_all_workspaces` is true (the list may still be non-empty).

## Example

```bash
curl https://api.anthropic.com/v1/organizations/federation_rules/$FEDERATION_RULE_ID \
    -H 'anthropic-version: 2026-10-21' \
    -H "Authorization: Bearer $ANTHROPIC_API_KEY"
```

### Response (200)

```json
{
  "id": "fdrl_01SDCCSbTxrXDpWc1phhtcfK",
  "applies_to_all_workspaces": true,
  "archived_at": "2019-12-27T18:11:19.117Z",
  "archived_by_actor_id": "archived_by_actor_id",
  "attributes": {
    "foo": "string"
  },
  "created_at": "2024-10-30T23:58:27.427722Z",
  "created_by_actor_id": "created_by_actor_id",
  "description": "description",
  "issuer_id": "issuer_id",
  "issuer_name": "issuer_name",
  "match": {
    "audience": "audience",
    "claims": {
      "foo": "string"
    },
    "condition": "condition",
    "subject_prefix": "subject_prefix"
  },
  "name": "prod-deploy-pipeline",
  "oauth_scope": "oauth_scope",
  "target": {
    "service_account_id": "svac_01SDCCSbTxrXDpWc1phhtcfK",
    "type": "service_account",
    "service_account_name": "service_account_name"
  },
  "token_lifetime_seconds": 0,
  "type": "federation_rule",
  "updated_at": "2024-10-30T23:58:27.427722Z",
  "updated_by_actor_id": "updated_by_actor_id",
  "workspace_id": "workspace_id",
  "workspace_ids": [
    "string"
  ]
}
```