---
title: Get File Metadata
url: https://platform.claude.com/docs/en/api/beta/files/retrieve_metadata
---

# Get File Metadata

**GET** `/v1/files/{file_id}`

Get File Metadata

## Path parameters

- `file_id: string`

  ID of the File.

## Headers

- `"anthropic-version": optional string`

  The version of the Claude API you want to use.

  Read more about versioning and our version history [here](https://platform.claude.com/docs/en/api/versioning?sdk=http).

- `"anthropic-beta": optional array of AnthropicBeta`

  Optional header to specify the beta version(s) you want to use.

  - `string`

  - `"computer-use-2024-10-22"`

  - `"computer-use-2025-01-24"`

  - `"output-128k-2025-02-19"`

  - `"mcp-client-2025-04-04"`

  - `"mcp-client-2025-11-20"`

  - `"dev-full-thinking-2025-05-14"`

  - `"interleaved-thinking-2025-05-14"`

  - `"code-execution-2025-05-22"`

  - `"context-1m-2025-08-07"`

  - `"context-management-2025-06-27"`

  - `"model-context-window-exceeded-2025-08-26"`

  - `"fast-mode-2026-02-01"`

  - `"output-300k-2026-03-24"`

  - `"user-profiles-2026-03-24"`

  - `"user-profiles-2026-08-18"`

  - `"user-profiles-2026-09-04"`

  - `"advisor-tool-2026-03-01"`

  - `"managed-agents-2026-04-01"`

  - `"dreaming-2026-04-21"`

  - `"thinking-token-count-2026-05-13"`

  - `"server-side-fallback-2026-06-01"`

  - `"server-side-fallback-2026-07-01"`

  - `"fallback-credit-2026-06-01"`

  - `"fallback-credit-2026-07-01"`

  - `"agent-memory-2026-07-22"`

  - `"mid-conversation-tool-changes-2026-07-01"`

  - `"compact-2026-01-12"`

  - `"computer-use-2025-11-24"`

  - `"mcp-tunnels-2026-06-22"`

  - `"structured-outputs-2025-11-13"`

  - `"task-budgets-2026-03-13"`

  - `"thinking-display-updates-2026-08-18"`

  - `"mid-conversation-output-config-2026-07-01"`

  - `"thinking-binding-controls-2026-08-01"`

  - `"mid-conversation-system-clear-at-2026-08-21"`

  - `"compact-2026-09-04"`

  - `"inline-tools-2026-09-15"`

  - `"mcp-client-2026-09-15"`

  - `"ce-plugins-2026-09-01"`

  - `"spend-limit-reads-2026-09-26"`

  - `"telemetry-destinations-2026-08-11"`

  - `"webhooks-2026-10-07"`

  - `"admin-user-sign-out-2026-10-08"`

  - `"message-threads-2026-08-12"`

  - `"analytics-usage-cost-2026-08-24"`

  - `"experimental-claude-tag-2026-10-21"`

  - `"admin-ip-allowlist-2026-10-22"`

  - `"ce-claude-code-managed-settings-2026-10-06"`

  - `"ce-connectors-2026-09-16"`

  - `"ce-project-tags-2026-10-09"`

  - `"efs-2026-10-01"`

  - `"google-managed-data-controls-2026-09-01"`

  - `"mcp-client-2026-11-21"`

  - `"platform-efs-attestation-2026-11-05"`

  - `"resumption-2026-10-08"`

  - `"thinking-display-titles-2026-12-01"`

  - `"user-profiles-billing-2026-10-01"`

- `"anthropic-workspace-id": optional string`

  Optional header to select the Workspace for this request. The value is a Workspace ID (for example, `wrkspc_011CZkZaBF1tNoB5wlCeusgy`).

  Only needed for credentials that can act on more than one Workspace. A credential that belongs to a specific Workspace may omit it; if sent, it must match that Workspace.

## Returns

- `BetaFileMetadata object`

  - `type: "file"`

    Object type.

    For files, this is always `"file"`.

  - `id: string`

    Unique object identifier.

    The format and length of IDs may change over time.

  - `created_at: string`

    RFC 3339 datetime string representing when the file was created.

    format: date-time

  - `filename: string`

    Original filename of the uploaded file.

    minLength: 1, maxLength: 500

  - `mime_type: string`

    MIME type of the file.

    minLength: 1, maxLength: 255

  - `size_bytes: number`

    Size of the file in bytes.

    minimum: 0

  - `downloadable: optional boolean`

    Whether the file can be downloaded.

    default: false

  - `expires_at: optional string or null`

    RFC 3339 datetime string representing when the file will expire and become unavailable for download. Null if the file does not expire. For files uploaded with `expires_in_seconds`, this is the upload time plus that value.

    format: date-time

  - `scope: optional BetaFileScope or null`

    The scope of this file, indicating the context in which it was created (e.g., a session).

    - `type: "session"`

      The type of scope (e.g., `"session"`).

    - `id: string`

      The ID of the scoping resource (e.g., the session ID).

## Errors

Any method can also return the general [HTTP errors](https://platform.claude.com/docs/en/api/errors?sdk=http).

Each code below is the value of `error.details.error_code` in the response body.

- `claude_code_key_creator_not_member` (HTTP status 400)

  The API key belongs to the Claude Code workspace, and the user who created it is no longer a member of the organization or of that workspace.

- `cmek_key_disabled` (HTTP status 400)

  The workspace's customer-managed encryption key is disabled or revoked. Re-enable the key, then retry.

- `cmek_key_network_blocked` (HTTP status 400)

  The key management service's network access controls blocked the request to the workspace's customer-managed encryption key. The key itself may be healthy.

- `organization_on_hold` (HTTP status 400)

  Anthropic has disabled the organization for trust and safety reasons. An organization disabled for any other reason, such as billing, does not get this code. `appeal_url`, when present, is where the organization can appeal.

## Example

```bash
curl https://api.anthropic.com/v1/files/$FILE_ID \
    -H 'anthropic-version: 2026-10-21' \
    -H "Authorization: Bearer $ANTHROPIC_API_KEY"
```

### Response (200)

```json
{
  "id": "file_011CNha8iCJcU1wXNR6q4V8w",
  "created_at": "2025-04-15T18:37:24.100435Z",
  "filename": "document.pdf",
  "mime_type": "application/pdf",
  "size_bytes": 102400,
  "type": "file",
  "downloadable": false,
  "expires_at": "2025-05-15T18:37:24.100435Z",
  "scope": {
    "id": "id",
    "type": "session"
  }
}
```

## Example (Claude Platform on AWS)

```bash
curl https://aws-external-anthropic.$AWS_REGION.api.aws/v1/files/$FILE_ID \
    -H 'anthropic-version: 2026-10-21' \
    --aws-sigv4 "aws:amz:$AWS_REGION:aws-external-anthropic" \
    --user "$AWS_ACCESS_KEY_ID:$AWS_SECRET_ACCESS_KEY" \
    -H "x-amz-security-token: $AWS_SESSION_TOKEN" \
    -H "anthropic-workspace-id: $ANTHROPIC_AWS_WORKSPACE_ID"
```

## Example (Google Cloud, Anthropic managed)

```bash
curl https://claude.googleapis.com/v1/projects/$ANTHROPIC_GOOGLE_CLOUD_PROJECT/locations/global/workspaces/$ANTHROPIC_GOOGLE_CLOUD_WORKSPACE_ID/invoke/v1/files/$FILE_ID \
    -H 'anthropic-version: 2026-10-21' \
    -H "Authorization: Bearer $(gcloud auth application-default print-access-token)"
```

## Example (Microsoft Foundry)

```bash
curl https://$ANTHROPIC_FOUNDRY_RESOURCE.services.ai.azure.com/anthropic/v1/files/$FILE_ID \
    -H 'anthropic-version: 2026-10-21' \
    -H "api-key: $ANTHROPIC_FOUNDRY_API_KEY"
```