---
title: Get Google-Managed Data Controls
url: https://platform.claude.com/docs/en/api/beta/user_profiles/providers/google/data_controls/retrieve
---

# Get Google-Managed Data Controls

**GET** `/v1/user_profiles/{user_profile_id}/providers/google/data_controls`

Get the profile's encryption keys and storage buckets for Claude on Google Cloud's Agent Platform, with each region's status.

## Path parameters

- `user_profile_id: string`

  The ID of the user profile whose Google-managed data controls to retrieve (`uprof_...`).

## Headers

- `"anthropic-version": optional string`

  The version of the Claude API you want to use.

  Read more about versioning and our version history [here](https://platform.claude.com/docs/en/api/versioning?sdk=http).

- `"anthropic-beta": optional array of AnthropicBeta`

  This endpoint is in beta: requests must send `google-managed-data-controls-2026-09-01` in this header.

  - `string`

  - `"computer-use-2024-10-22"`

  - `"computer-use-2025-01-24"`

  - `"output-128k-2025-02-19"`

  - `"mcp-client-2025-04-04"`

  - `"mcp-client-2025-11-20"`

  - `"dev-full-thinking-2025-05-14"`

  - `"interleaved-thinking-2025-05-14"`

  - `"code-execution-2025-05-22"`

  - `"context-1m-2025-08-07"`

  - `"context-management-2025-06-27"`

  - `"model-context-window-exceeded-2025-08-26"`

  - `"fast-mode-2026-02-01"`

  - `"output-300k-2026-03-24"`

  - `"user-profiles-2026-03-24"`

  - `"user-profiles-2026-08-18"`

  - `"user-profiles-2026-09-04"`

  - `"advisor-tool-2026-03-01"`

  - `"managed-agents-2026-04-01"`

  - `"dreaming-2026-04-21"`

  - `"thinking-token-count-2026-05-13"`

  - `"server-side-fallback-2026-06-01"`

  - `"server-side-fallback-2026-07-01"`

  - `"fallback-credit-2026-06-01"`

  - `"fallback-credit-2026-07-01"`

  - `"agent-memory-2026-07-22"`

  - `"mid-conversation-tool-changes-2026-07-01"`

  - `"compact-2026-01-12"`

  - `"computer-use-2025-11-24"`

  - `"mcp-tunnels-2026-06-22"`

  - `"structured-outputs-2025-11-13"`

  - `"task-budgets-2026-03-13"`

  - `"thinking-display-updates-2026-08-18"`

  - `"mid-conversation-output-config-2026-07-01"`

  - `"thinking-binding-controls-2026-08-01"`

  - `"mid-conversation-system-clear-at-2026-08-21"`

  - `"compact-2026-09-04"`

  - `"inline-tools-2026-09-15"`

  - `"mcp-client-2026-09-15"`

  - `"ce-plugins-2026-09-01"`

  - `"spend-limit-reads-2026-09-26"`

  - `"telemetry-destinations-2026-08-11"`

  - `"webhooks-2026-10-07"`

  - `"admin-user-sign-out-2026-10-08"`

  - `"message-threads-2026-08-12"`

  - `"analytics-usage-cost-2026-08-24"`

  - `"experimental-claude-tag-2026-10-21"`

  - `"admin-ip-allowlist-2026-10-22"`

  - `"ce-claude-code-managed-settings-2026-10-06"`

  - `"ce-connectors-2026-09-16"`

  - `"ce-project-tags-2026-10-09"`

  - `"efs-2026-10-01"`

  - `"google-managed-data-controls-2026-09-01"`

  - `"mcp-client-2026-11-21"`

  - `"platform-efs-attestation-2026-11-05"`

  - `"resumption-2026-10-08"`

  - `"thinking-display-titles-2026-12-01"`

  - `"user-profiles-billing-2026-10-01"`

- `"anthropic-workspace-id": optional string`

  Optional header to select the Workspace for this request. The value is a Workspace ID (for example, `wrkspc_011CZkZaBF1tNoB5wlCeusgy`).

  Only needed for credentials that can act on more than one Workspace. A credential that belongs to a specific Workspace may omit it; if sent, it must match that Workspace.

## Returns

- `BetaGoogleManagedDataControls object`

  A user profile's encryption key and storage bucket settings for Claude on Google Cloud's Agent Platform. Every user profile has one of these objects. You can read and update it, but not create or delete it. Keys and buckets are set for each region. A request's region depends on the Google endpoint it is sent to: `us` is the US multi-region endpoint and the regional endpoint of every location whose name starts with `us-`, `eu` is the EU multi-region endpoint and the regional endpoint of every location whose name starts with `europe-`, `sg` is the `asia-southeast1` regional endpoint, and `global` is the global endpoint, wherever Google serves the request. Anthropic may add regions.

  - `type: "google_managed_data_controls"`

    Object type. Always `google_managed_data_controls`.

  - `bucket_label_value: string`

    The label value that every bucket set up for this profile must have. It never changes.

  - `cmek: BetaGoogleManagedCMEKControl`

    The customer-managed encryption key control: the key in the end customer's Google Cloud KMS that is set for each region.

    - `BetaGoogleManagedCMEKDisabled object`

      The control is off and has no keys.

      - `type: "disabled"`

      - `retired_keys: array of BetaGoogleManagedRetiredKey`

        Keys that a region has retired, earliest `expires_at` first.

        - `expires_at: string`

          When this entry is removed, in RFC 3339 format.

          format: date-time

        - `external_key_id: string`

          The ID of the retired External Key (`ekey_...`).

        - `region: string`

          The code of the region that retired the key.

    - `BetaGoogleManagedCMEKEnabled object`

      The control is on and has a key for at least one region.

      - `type: "enabled"`

      - `external_key_ids: map[string]`

        The ID of the External Key configured for each region (`ekey_...`), keyed by region code. A region with no key is left out.

      - `retired_keys: array of BetaGoogleManagedRetiredKey`

        Keys that a region has retired, earliest `expires_at` first.

        - `expires_at: string`

          When this entry is removed, in RFC 3339 format.

          format: date-time

        - `external_key_id: string`

          The ID of the retired External Key (`ekey_...`).

        - `region: string`

          The code of the region that retired the key.

      - `status: map[BetaGoogleManagedCMEKRegionStatus]`

        Each region's status for the control, keyed by region code. A region that your organization is not offered may have no entry, and Anthropic may add regions.

        - `BetaGoogleManagedCMEKRegionNotConfigured object`

          No key is set for this region.

          - `type: "not_configured"`

          - `effective_external_key_id: string or null`

            The ID of the External Key that the region applies now (`ekey_...`). While a replacement key is `pending` or `failed`, this is the previous key. `null` when the region applies no key.

        - `BetaGoogleManagedCMEKRegionPending object`

          The region is validating the configured key, or the key has passed validation and the region has not started to apply it.

          - `type: "pending"`

          - `effective_external_key_id: string or null`

            The ID of the External Key that the region applies now (`ekey_...`). While a replacement key is `pending` or `failed`, this is the previous key. `null` when the region applies no key.

          - `error: string or null`

            Why the latest validation attempt failed. `null` when no attempt has failed.

        - `BetaGoogleManagedCMEKRegionActive object`

          The configured key passed validation, and the region applies it.

          - `type: "active"`

          - `effective_external_key_id: string or null`

            The ID of the External Key that the region applies now (`ekey_...`). While a replacement key is `pending` or `failed`, this is the previous key. `null` when the region applies no key.

          - `error: string or null`

            Why Google Cloud KMS refused the region's latest use of the key. `null` when the region has no refusal to report. A `null` does not mean that the key works.

          - `last_checked_at: string or null`

            When the region last got a successful answer from Google Cloud KMS for the key, in RFC 3339 format. `null` when it has none to report.

            format: date-time

          - `validated_at: string`

            When the status last became `active`, in RFC 3339 format.

            format: date-time

        - `BetaGoogleManagedCMEKRegionFailed object`

          The region stopped retrying validation before the configured key passed. To restart validation, send the region a key again. It can be the same key.

          - `type: "failed"`

          - `effective_external_key_id: string or null`

            The ID of the External Key that the region applies now (`ekey_...`). While a replacement key is `pending` or `failed`, this is the previous key. `null` when the region applies no key.

          - `error: string`

            Why the region cannot use the configured key.

        - `BetaGoogleManagedCMEKRegionSuspended object`

          Anthropic has withdrawn or paused its approval of customer-managed keys for this profile, so the region does not apply the control.

          - `type: "suspended"`

          - `effective_external_key_id: string or null`

            The ID of the External Key that the region applies now (`ekey_...`). While a replacement key is `pending` or `failed`, this is the previous key. `null` when the region applies no key.

  - `storage: BetaGoogleManagedStorageControl`

    The customer-owned storage control: the end customer's Cloud Storage bucket that is set for each region.

    - `BetaGoogleManagedStorageDisabled object`

      The control is off and has no buckets.

      - `type: "disabled"`

      - `retired_buckets: array of BetaGoogleManagedRetiredBucket`

        Buckets that a region has retired, earliest `expires_at` first.

        - `bucket_name: string`

          The bucket's Cloud Storage name.

        - `expires_at: string`

          When this entry is removed, in RFC 3339 format.

          format: date-time

        - `project_number: string`

          The number of the Google Cloud project that holds the bucket, in decimal.

        - `region: string`

          The code of the region that retired the bucket.

    - `BetaGoogleManagedStorageEnabled object`

      The control is on and has a bucket for at least one region.

      - `type: "enabled"`

      - `buckets: map[BetaGoogleManagedStorageBucket]`

        The bucket configured for each region, keyed by region code. A region with no bucket is left out.

        - `bucket_name: string`

          The bucket's Cloud Storage name.

        - `kms_key_name: string or null`

          The resource name of the Cloud KMS key that the bucket encrypts objects under by default. `null` until the region has confirmed the bucket, and when the bucket has no default key.

        - `location: string or null`

          The bucket's location, as Cloud Storage reports it. `null` until the region has confirmed the bucket.

        - `project_id: string or null`

          The ID of the project that holds the bucket. `null` until the region has confirmed the bucket.

        - `project_number: string`

          The number of the Google Cloud project that holds the bucket, in decimal.

      - `retired_buckets: array of BetaGoogleManagedRetiredBucket`

        Buckets that a region has retired, earliest `expires_at` first.

        - `bucket_name: string`

          The bucket's Cloud Storage name.

        - `expires_at: string`

          When this entry is removed, in RFC 3339 format.

          format: date-time

        - `project_number: string`

          The number of the Google Cloud project that holds the bucket, in decimal.

        - `region: string`

          The code of the region that retired the bucket.

      - `status: map[BetaGoogleManagedStorageRegionStatus]`

        Each region's status for the control, keyed by region code. A region that your organization is not offered may have no entry, and Anthropic may add regions.

        - `BetaGoogleManagedStorageRegionNotConfigured object`

          No bucket is set for this region.

          - `type: "not_configured"`

          - `effective_bucket: BetaGoogleManagedBucketReference or null`

            The bucket that the region applies now. While a replacement bucket is `pending` or `failed`, this is the previous bucket. `null` when the region applies no bucket.

            - `bucket_name: string`

              The bucket's Cloud Storage name.

            - `project_number: string`

              The number of the Google Cloud project that holds the bucket, in decimal.

        - `BetaGoogleManagedStorageRegionPending object`

          The region is verifying the configured bucket.

          - `type: "pending"`

          - `effective_bucket: BetaGoogleManagedBucketReference or null`

            The bucket that the region applies now. While a replacement bucket is `pending` or `failed`, this is the previous bucket. `null` when the region applies no bucket.

          - `failed_checks: array of BetaGoogleManagedStorageFailedCheck`

            The checks that the latest reported verification attempt failed. Empty when none has failed.

            - `check: "label_mismatch" or "location_mismatch" or "encryption" or 8 more`

              Which check failed, such as `label_mismatch` or `grant_mismatch`. Anthropic may add values.

              - `"label_mismatch"`

              - `"location_mismatch"`

              - `"encryption"`

              - `"versioning"`

              - `"bucket_settings"`

              - `"lifecycle_rules"`

              - `"deletion_policy"`

              - `"grant_mismatch"`

              - `"kms_key_refused"`

              - `"probe_failed"`

              - `"project_not_verified"`

            - `message: string`

              What failed and, where the end customer can fix it, what to change.

            - `role: "ingest" or "read" or "maintenance" or 2 more or null`

              On a check about one of the accounts that Anthropic uses to reach the bucket, that account's kind of access, such as `ingest`. `null` on any other check. Anthropic may add values.

              - `"ingest"`

              - `"read"`

              - `"maintenance"`

              - `"media_erasure"`

              - `"verify"`

        - `BetaGoogleManagedStorageRegionActive object`

          The configured bucket passed verification, and the region applies it.

          - `type: "active"`

          - `effective_bucket: BetaGoogleManagedBucketReference or null`

            The bucket that the region applies now. While a replacement bucket is `pending` or `failed`, this is the previous bucket. `null` when the region applies no bucket.

          - `failed_checks: array of BetaGoogleManagedStorageFailedCheck`

            The checks that the latest reported daily verification failed. Empty when it passed.

            - `check: "label_mismatch" or "location_mismatch" or "encryption" or 8 more`

              Which check failed, such as `label_mismatch` or `grant_mismatch`. Anthropic may add values.

            - `message: string`

              What failed and, where the end customer can fix it, what to change.

            - `role: "ingest" or "read" or "maintenance" or 2 more or null`

              On a check about one of the accounts that Anthropic uses to reach the bucket, that account's kind of access, such as `ingest`. `null` on any other check. Anthropic may add values.

          - `validated_at: string`

            When the status last became `active`, in RFC 3339 format.

            format: date-time

        - `BetaGoogleManagedStorageRegionFailed object`

          The region stopped retrying verification before the configured bucket passed. To restart verification, send the region a bucket again. It can be the same bucket.

          - `type: "failed"`

          - `effective_bucket: BetaGoogleManagedBucketReference or null`

            The bucket that the region applies now. While a replacement bucket is `pending` or `failed`, this is the previous bucket. `null` when the region applies no bucket.

          - `failed_checks: array of BetaGoogleManagedStorageFailedCheck`

            The checks that the last reported verification attempt failed.

            - `check: "label_mismatch" or "location_mismatch" or "encryption" or 8 more`

              Which check failed, such as `label_mismatch` or `grant_mismatch`. Anthropic may add values.

            - `message: string`

              What failed and, where the end customer can fix it, what to change.

            - `role: "ingest" or "read" or "maintenance" or 2 more or null`

              On a check about one of the accounts that Anthropic uses to reach the bucket, that account's kind of access, such as `ingest`. `null` on any other check. Anthropic may add values.

        - `BetaGoogleManagedStorageRegionSuspended object`

          Anthropic has withdrawn or paused its approval of customer-owned storage for this profile, so the region does not apply the control.

          - `type: "suspended"`

          - `effective_bucket: BetaGoogleManagedBucketReference or null`

            The bucket that the region applies now. While a replacement bucket is `pending` or `failed`, this is the previous bucket. `null` when the region applies no bucket.

  - `updated_at: string`

    When an update last changed a control, or a region's status last changed, in RFC 3339 format. A region that starts or stops reading `suspended`, a change to `last_checked_at` alone, and the removal of a retired entry do not count.

    format: date-time

  - `user_profile_id: string`

    The ID of the user profile that these controls belong to (`uprof_...`).

## Example

```bash
curl https://api.anthropic.com/v1/user_profiles/$USER_PROFILE_ID/providers/google/data_controls \
    -H 'anthropic-version: 2026-10-21' \
    -H 'anthropic-beta: user-profiles-2026-09-04,google-managed-data-controls-2026-09-01' \
    -H "Authorization: Bearer $ANTHROPIC_API_KEY"
```

### Response (200)

```json
{
  "bucket_label_value": "2f6d8c3a-91b4-4e57-8a0c-d5e1f7b3a924",
  "cmek": {
    "retired_keys": [
      {
        "expires_at": "2026-09-29T09:14:03Z",
        "external_key_id": "ekey_01SDCCSbTxrXDpWc1phhtcfK",
        "region": "us"
      }
    ],
    "type": "disabled"
  },
  "storage": {
    "retired_buckets": [],
    "type": "disabled"
  },
  "type": "google_managed_data_controls",
  "updated_at": "2026-08-30T09:14:03Z",
  "user_profile_id": "uprof_011CZkZCu8hGbp5mYRQgUmz9"
}
```