---
title: Get Google-Managed Project Data Controls
url: https://platform.claude.com/docs/en/api/beta/organization/providers/google/projects/data_controls/retrieve
---

# Get Google-Managed Project Data Controls

**GET** `/v1/organizations/providers/google/projects/{project_number}/data_controls`

Get a Google Cloud project's encryption keys and storage buckets for Claude on Google Cloud's Agent Platform, with each region's status.

Your organization must have proved that it owns the project.

## Path parameters

- `project_number: string`

  The Google Cloud project's number, such as `123456789012`, not its project ID.

## Headers

- `"anthropic-version": optional string`

  The version of the Claude API you want to use.

  Read more about versioning and our version history [here](https://platform.claude.com/docs/en/api/versioning?sdk=http).

- `"anthropic-beta": array of AnthropicBeta`

  This endpoint is in beta: requests must send `google-managed-data-controls-2026-09-01` in this header.

  - `string`

  - `"computer-use-2024-10-22"`

  - `"computer-use-2025-01-24"`

  - `"output-128k-2025-02-19"`

  - `"mcp-client-2025-04-04"`

  - `"mcp-client-2025-11-20"`

  - `"dev-full-thinking-2025-05-14"`

  - `"interleaved-thinking-2025-05-14"`

  - `"code-execution-2025-05-22"`

  - `"context-1m-2025-08-07"`

  - `"context-management-2025-06-27"`

  - `"model-context-window-exceeded-2025-08-26"`

  - `"fast-mode-2026-02-01"`

  - `"output-300k-2026-03-24"`

  - `"user-profiles-2026-03-24"`

  - `"user-profiles-2026-08-18"`

  - `"user-profiles-2026-09-04"`

  - `"advisor-tool-2026-03-01"`

  - `"managed-agents-2026-04-01"`

  - `"dreaming-2026-04-21"`

  - `"thinking-token-count-2026-05-13"`

  - `"server-side-fallback-2026-06-01"`

  - `"server-side-fallback-2026-07-01"`

  - `"fallback-credit-2026-06-01"`

  - `"fallback-credit-2026-07-01"`

  - `"agent-memory-2026-07-22"`

  - `"mid-conversation-tool-changes-2026-07-01"`

  - `"compact-2026-01-12"`

  - `"computer-use-2025-11-24"`

  - `"mcp-tunnels-2026-06-22"`

  - `"structured-outputs-2025-11-13"`

  - `"task-budgets-2026-03-13"`

  - `"thinking-display-updates-2026-08-18"`

  - `"mid-conversation-output-config-2026-07-01"`

  - `"thinking-binding-controls-2026-08-01"`

  - `"mid-conversation-system-clear-at-2026-08-21"`

  - `"compact-2026-09-04"`

  - `"inline-tools-2026-09-15"`

  - `"mcp-client-2026-09-15"`

  - `"ce-plugins-2026-09-01"`

  - `"spend-limit-reads-2026-09-26"`

  - `"telemetry-destinations-2026-08-11"`

  - `"webhooks-2026-10-07"`

  - `"admin-user-sign-out-2026-10-08"`

  - `"message-threads-2026-08-12"`

  - `"analytics-usage-cost-2026-08-24"`

  - `"experimental-claude-tag-2026-10-21"`

  - `"admin-ip-allowlist-2026-10-22"`

  - `"ce-claude-code-managed-settings-2026-10-06"`

  - `"ce-connectors-2026-09-16"`

  - `"ce-project-tags-2026-10-09"`

  - `"efs-2026-10-01"`

  - `"google-managed-data-controls-2026-09-01"`

  - `"mcp-client-2026-11-21"`

  - `"platform-efs-attestation-2026-11-05"`

  - `"resumption-2026-10-08"`

  - `"thinking-display-titles-2026-12-01"`

  - `"user-profiles-billing-2026-10-01"`

## Returns

- `BetaGoogleManagedProjectDataControls object`

  A Google Cloud project's encryption key and storage bucket settings for Claude on Google Cloud's Agent Platform. Your organization has one of these objects for each Google Cloud project that it has proved it owns. You can read and update it, but not create or delete it. Keys and buckets are set for each region. A request's region depends on the Google endpoint it is sent to: `us` is the US multi-region endpoint and the regional endpoint of every location whose name starts with `us-`, `eu` is the EU multi-region endpoint and the regional endpoint of every location whose name starts with `europe-`, `sg` is the `asia-southeast1` regional endpoint, and `global` is the global endpoint, wherever Google serves the request. Anthropic may add regions.

  - `type: "google_managed_project_data_controls"`

    Object type. Always `google_managed_project_data_controls`.

    default: google_managed_project_data_controls

  - `cmek: BetaGoogleManagedProjectCMEKControl`

    The customer-managed encryption key control: the key in your Google Cloud KMS that is set for each region. It covers the project's requests that name no user profile, or a user profile that has no key of its own for the project.

    - `BetaGoogleManagedProjectCMEKDisabled object`

      The control is off and has no keys.

      - `type: "disabled"`

        default: disabled

      - `retired_keys: array of BetaGoogleManagedProjectRetiredKey`

        Keys that a region has retired, earliest `expires_at` first.

        - `expires_at: string`

          When this entry is removed, in RFC 3339 format.

          format: date-time

        - `external_key_id: string`

          The ID of the retired External Key (`ekey_...`).

        - `region: string`

          The code of the region that retired the key.

    - `BetaGoogleManagedProjectCMEKEnabled object`

      The control is on and has a key for at least one region.

      - `type: "enabled"`

        default: enabled

      - `external_key_ids: map[string]`

        The ID of the External Key configured for each region (`ekey_...`), keyed by region code. A region with no key is left out.

      - `retired_keys: array of BetaGoogleManagedProjectRetiredKey`

        Keys that a region has retired, earliest `expires_at` first.

        - `expires_at: string`

          When this entry is removed, in RFC 3339 format.

          format: date-time

        - `external_key_id: string`

          The ID of the retired External Key (`ekey_...`).

        - `region: string`

          The code of the region that retired the key.

      - `status: map[BetaGoogleManagedProjectCMEKRegionStatus]`

        Each region's status for the control, keyed by region code. A region that your organization is not offered may have no entry, and Anthropic may add regions.

        - `BetaGoogleManagedProjectCMEKRegionNotConfigured object`

          No key is set for this region.

          - `type: "not_configured"`

            default: not_configured

          - `effective_external_key_id: string or null`

            The ID of the External Key that the region applies now (`ekey_...`). While a replacement key is `pending` or `failed`, this is the previous key. `null` when the region applies no key.

        - `BetaGoogleManagedProjectCMEKRegionPending object`

          The region is validating the configured key, or the key has passed validation and the region has not started to apply it.

          - `type: "pending"`

            default: pending

          - `effective_external_key_id: string or null`

            The ID of the External Key that the region applies now (`ekey_...`). While a replacement key is `pending` or `failed`, this is the previous key. `null` when the region applies no key.

          - `error: string or null`

            Why the latest validation attempt failed. `null` when no attempt has failed.

        - `BetaGoogleManagedProjectCMEKRegionActive object`

          The configured key passed validation, and the region applies it.

          - `type: "active"`

            default: active

          - `effective_external_key_id: string or null`

            The ID of the External Key that the region applies now (`ekey_...`). While a replacement key is `pending` or `failed`, this is the previous key. `null` when the region applies no key.

          - `error: string or null`

            Why Google Cloud KMS refused the region's latest use of the key. `null` when the region has no refusal to report. A `null` does not mean that the key works.

          - `last_checked_at: string or null`

            When the region last got a successful answer from Google Cloud KMS for the key, in RFC 3339 format. `null` when it has none to report.

            format: date-time

          - `validated_at: string`

            When the status last became `active`, in RFC 3339 format.

            format: date-time

        - `BetaGoogleManagedProjectCMEKRegionFailed object`

          The region stopped retrying validation before the configured key passed. To restart validation, send the region a key again. It can be the same key.

          - `type: "failed"`

            default: failed

          - `effective_external_key_id: string or null`

            The ID of the External Key that the region applies now (`ekey_...`). While a replacement key is `pending` or `failed`, this is the previous key. `null` when the region applies no key.

          - `error: string`

            Why the region cannot use the configured key.

        - `BetaGoogleManagedProjectCMEKRegionSuspended object`

          Anthropic has withdrawn or paused its approval of customer-managed keys for this project, so the region does not apply the control.

          - `type: "suspended"`

            default: suspended

          - `effective_external_key_id: string or null`

            The ID of the External Key that the region applies now (`ekey_...`). While a replacement key is `pending` or `failed`, this is the previous key. `null` when the region applies no key.

  - `project_number: string`

    The number of the Google Cloud project that these controls belong to, in decimal.

  - `storage: BetaGoogleManagedProjectStorageControl`

    The customer-owned storage control: your Cloud Storage bucket that is set for each region. It covers the project's requests that name no user profile, or a user profile that has no bucket of its own for the project.

    - `BetaGoogleManagedProjectStorageDisabled object`

      The control is off and has no buckets.

      - `type: "disabled"`

        default: disabled

      - `retired_buckets: array of BetaGoogleManagedProjectRetiredBucket`

        Buckets that a region has retired, earliest `expires_at` first.

        - `bucket_name: string`

          The bucket's Cloud Storage name.

        - `expires_at: string`

          When this entry is removed, in RFC 3339 format.

          format: date-time

        - `project_number: string`

          The number of the Google Cloud project that holds the bucket, in decimal.

        - `region: string`

          The code of the region that retired the bucket.

    - `BetaGoogleManagedProjectStorageEnabled object`

      The control is on and has a bucket for at least one region.

      - `type: "enabled"`

        default: enabled

      - `buckets: map[BetaGoogleManagedProjectStorageBucket]`

        The bucket configured for each region, keyed by region code. A region with no bucket is left out.

        - `bucket_name: string`

          The bucket's Cloud Storage name.

        - `kms_key_name: string or null`

          The resource name of the Cloud KMS key that the bucket encrypts objects under by default. `null` until the region has confirmed the bucket, and when the bucket has no default key.

        - `location: string or null`

          The bucket's location, as Cloud Storage reports it. `null` until the region has confirmed the bucket.

        - `project_id: string or null`

          The ID of the project that holds the bucket. `null` until the region has confirmed the bucket.

        - `project_number: string`

          The number of the Google Cloud project that holds the bucket, in decimal.

      - `retired_buckets: array of BetaGoogleManagedProjectRetiredBucket`

        Buckets that a region has retired, earliest `expires_at` first.

        - `bucket_name: string`

          The bucket's Cloud Storage name.

        - `expires_at: string`

          When this entry is removed, in RFC 3339 format.

          format: date-time

        - `project_number: string`

          The number of the Google Cloud project that holds the bucket, in decimal.

        - `region: string`

          The code of the region that retired the bucket.

      - `status: map[BetaGoogleManagedProjectStorageRegionStatus]`

        Each region's status for the control, keyed by region code. A region that your organization is not offered may have no entry, and Anthropic may add regions.

        - `BetaGoogleManagedProjectStorageRegionNotConfigured object`

          No bucket is set for this region.

          - `type: "not_configured"`

            default: not_configured

          - `effective_bucket: BetaGoogleManagedProjectEffectiveBucket or null`

            The bucket that the region applies now. While a replacement bucket is `pending` or `failed`, this is the previous bucket. `null` when the region applies no bucket.

            - `bucket_name: string`

              The bucket's Cloud Storage name.

            - `project_number: string`

              The number of the Google Cloud project that holds the bucket, in decimal.

        - `BetaGoogleManagedProjectStorageRegionPending object`

          The region is verifying the configured bucket.

          - `type: "pending"`

            default: pending

          - `effective_bucket: BetaGoogleManagedProjectEffectiveBucket or null`

            The bucket that the region applies now. While a replacement bucket is `pending` or `failed`, this is the previous bucket. `null` when the region applies no bucket.

          - `failed_checks: array of BetaGoogleManagedProjectStorageFailedCheck`

            The checks that the latest reported verification attempt failed. Empty when none has failed.

            - `check: "bucket_settings" or "deletion_policy" or "encryption" or 8 more`

              Which check failed, such as `label_mismatch` or `grant_mismatch`. Anthropic may add values.

              - `"bucket_settings"`

              - `"deletion_policy"`

              - `"encryption"`

              - `"grant_mismatch"`

              - `"kms_key_refused"`

              - `"label_mismatch"`

              - `"lifecycle_rules"`

              - `"location_mismatch"`

              - `"probe_failed"`

              - `"project_not_verified"`

              - `"versioning"`

            - `message: string`

              What failed and, where you can fix it, what to change.

            - `role: "ingest" or "maintenance" or "media_erasure" or 2 more or null`

              On a check about one of the accounts that Anthropic uses to reach the bucket, that account's kind of access, such as `ingest`. `null` on any other check. Anthropic may add values.

              - `"ingest"`

              - `"maintenance"`

              - `"media_erasure"`

              - `"read"`

              - `"verify"`

        - `BetaGoogleManagedProjectStorageRegionActive object`

          The configured bucket passed verification, and the region applies it.

          - `type: "active"`

            default: active

          - `effective_bucket: BetaGoogleManagedProjectEffectiveBucket or null`

            The bucket that the region applies now. While a replacement bucket is `pending` or `failed`, this is the previous bucket. `null` when the region applies no bucket.

          - `failed_checks: array of BetaGoogleManagedProjectStorageFailedCheck`

            The checks that the latest reported daily verification failed. Empty when it passed.

            - `check: "bucket_settings" or "deletion_policy" or "encryption" or 8 more`

              Which check failed, such as `label_mismatch` or `grant_mismatch`. Anthropic may add values.

            - `message: string`

              What failed and, where you can fix it, what to change.

            - `role: "ingest" or "maintenance" or "media_erasure" or 2 more or null`

              On a check about one of the accounts that Anthropic uses to reach the bucket, that account's kind of access, such as `ingest`. `null` on any other check. Anthropic may add values.

          - `validated_at: string`

            When the status last became `active`, in RFC 3339 format.

            format: date-time

        - `BetaGoogleManagedProjectStorageRegionFailed object`

          The region stopped retrying verification before the configured bucket passed. To restart verification, send the region a bucket again. It can be the same bucket.

          - `type: "failed"`

            default: failed

          - `effective_bucket: BetaGoogleManagedProjectEffectiveBucket or null`

            The bucket that the region applies now. While a replacement bucket is `pending` or `failed`, this is the previous bucket. `null` when the region applies no bucket.

          - `failed_checks: array of BetaGoogleManagedProjectStorageFailedCheck`

            The checks that the last reported verification attempt failed.

            - `check: "bucket_settings" or "deletion_policy" or "encryption" or 8 more`

              Which check failed, such as `label_mismatch` or `grant_mismatch`. Anthropic may add values.

            - `message: string`

              What failed and, where you can fix it, what to change.

            - `role: "ingest" or "maintenance" or "media_erasure" or 2 more or null`

              On a check about one of the accounts that Anthropic uses to reach the bucket, that account's kind of access, such as `ingest`. `null` on any other check. Anthropic may add values.

        - `BetaGoogleManagedProjectStorageRegionSuspended object`

          Anthropic has withdrawn or paused its approval of customer-owned storage for this project, so the region does not apply the control.

          - `type: "suspended"`

            default: suspended

          - `effective_bucket: BetaGoogleManagedProjectEffectiveBucket or null`

            The bucket that the region applies now. While a replacement bucket is `pending` or `failed`, this is the previous bucket. `null` when the region applies no bucket.

  - `updated_at: string`

    When an update last changed a control, or a region's status last changed, in RFC 3339 format. A region that starts or stops reading `suspended`, a change to `last_checked_at` alone, and the removal of a retired entry do not count.

    format: date-time

## Example

```bash
curl https://api.anthropic.com/v1/organizations/providers/google/projects/$PROJECT_NUMBER/data_controls \
    -H 'anthropic-version: 2026-10-21' \
    -H 'anthropic-beta: google-managed-data-controls-2026-09-01' \
    -H "Authorization: Bearer $ANTHROPIC_API_KEY"
```

### Response (200)

```json
{
  "cmek": {
    "retired_keys": [
      {
        "expires_at": "2019-12-27T18:11:19.117Z",
        "external_key_id": "ekey_01SDCCSbTxrXDpWc1phhtcfK",
        "region": "us"
      }
    ],
    "type": "disabled"
  },
  "project_number": "123456789012",
  "storage": {
    "retired_buckets": [
      {
        "bucket_name": "bucket_name",
        "expires_at": "2019-12-27T18:11:19.117Z",
        "project_number": "project_number",
        "region": "us"
      }
    ],
    "type": "disabled"
  },
  "type": "google_managed_project_data_controls",
  "updated_at": "2019-12-27T18:11:19.117Z"
}
```