---
title: Get Invite
url: https://platform.claude.com/docs/en/api/beta/organization/invites/retrieve
---

# Get Invite

**GET** `/v1/organizations/invites/{invite_id}`

Retrieve an invite by ID.

## Path parameters

- `invite_id: string`

  ID of the Invite.

## Headers

- `"anthropic-version": optional string`

  The version of the Claude API you want to use.

  Read more about versioning and our version history [here](https://platform.claude.com/docs/en/api/versioning?sdk=http).

## Returns

- `BetaOrganizationInvite object`

  - `type: "invite"`

    Object type.

    For Invites, this is always `"invite"`.

    default: invite

  - `id: string`

    ID of the Invite.

  - `accepted_at: string or null`

    RFC 3339 datetime string indicating when the Invite was accepted, or null.

    format: date-time

  - `created_by: BetaOrganizationInviteActor or null`

    Who sent the Invite: a User, a service account, an API key or Anthropic. Null if the sender isn't recorded.

    - `BetaOrganizationInviteUserActor object`

      - `type: "user_actor"`

        Actor type. Always `"user_actor"` for a User.

        default: user_actor

      - `user_id: string`

        ID of the User who sent the Invite.

    - `BetaOrganizationInviteServiceAccountActor object`

      - `type: "service_account_actor"`

        Actor type. Always `"service_account_actor"` for a service account.

        default: service_account_actor

      - `service_account_id: string`

        ID of the service account that sent the Invite.

    - `BetaOrganizationInviteAdminAPIKeyActor object`

      - `type: "admin_api_key_actor"`

        Actor type. Always `"admin_api_key_actor"` for an Admin API key.

        default: admin_api_key_actor

      - `admin_api_key_id: string`

        ID of the Admin API key that sent the Invite.

    - `BetaOrganizationInviteAPIActor object`

      - `type: "api_actor"`

        Actor type. Always `"api_actor"` for an API key.

        default: api_actor

      - `api_key_id: string`

        ID of the API key that sent the Invite.

    - `BetaOrganizationInviteAnthropicActor object`

      - `type: "anthropic_actor"`

        Actor type. Always `"anthropic_actor"` for Anthropic staff.

        default: anthropic_actor

      - `email_address: unknown or null`

        Always null. Anthropic staff aren't named.

  - `email: string`

    Email of the User being invited.

  - `expires_at: string`

    RFC 3339 datetime string indicating when the Invite expires.

    format: date-time

  - `invited_at: string`

    RFC 3339 datetime string indicating when the Invite was created.

    format: date-time

  - `rbac_group_ids: array of string`

    RBAC group IDs recorded on the Invite (Claude Enterprise organizations), to be assigned to the User when the Invite is accepted. `[]` when none.

  - `role: BetaOrganizationRole`

    Organization role of the User.

    - `"admin"`

    - `"billing"`

    - `"claude_code_user"`

    - `"developer"`

    - `"managed"`

    - `"membership_admin"`

    - `"owner"`

    - `"primary_owner"`

    - `"user"`

  - `status: "accepted" or "deleted" or "expired" or "pending"`

    Status of the Invite.

    - `"accepted"`

    - `"deleted"`

    - `"expired"`

    - `"pending"`

## Example

```bash
curl https://api.anthropic.com/v1/organizations/invites/$INVITE_ID \
    -H 'anthropic-version: 2026-10-21' \
    -H "Authorization: Bearer $ANTHROPIC_API_KEY"
```

### Response (200)

```json
{
  "id": "invite_015gWxCN9Hfg2QhZwTK7Mdeu",
  "accepted_at": "2019-12-27T18:11:19.117Z",
  "created_by": {
    "type": "user_actor",
    "user_id": "user_01WxYzAbCdEfGhJkMnPqRsTu"
  },
  "email": "user@example.com",
  "expires_at": "2024-11-20T23:58:27.427722Z",
  "invited_at": "2024-10-30T23:58:27.427722Z",
  "rbac_group_ids": [
    "string"
  ],
  "role": "admin",
  "status": "pending",
  "type": "invite"
}
```