---
title: Get IP Allowlist
url: https://platform.claude.com/docs/en/api/beta/organization/ip_allowlist/retrieve
---

# Get IP Allowlist

**GET** `/v1/organizations/ip_allowlist`

Retrieve the organization's IP allowlist and whether it is enforced.

**Accepted credentials:** in a Claude Enterprise organization, an organization-level Admin API key with the `read:ip_allowlist`, `write:ip_allowlist` or `read:org_audit` scope. In a Claude Console organization, an Admin API key, an OAuth access token with the `org:admin` scope, or a personal key or service account key that isn't scoped to a workspace and whose linked account has the admin role.

While the list is enforced and holds a range, a request from an address outside it returns `403`.

Every request must include the beta header `anthropic-beta: admin-ip-allowlist-2026-10-22`. A request without it, or from an organization not enabled for this beta, returns `404`. The IP Allowlist API is in beta and is available to Claude Enterprise and Claude Console organizations. It is not available to organizations managed through a cloud provider.

## Headers

- `"anthropic-version": optional string`

  The version of the Claude API you want to use.

  Read more about versioning and our version history [here](https://platform.claude.com/docs/en/api/versioning?sdk=http).

- `"anthropic-beta": array of AnthropicBeta`

  This endpoint is in beta: requests must send `admin-ip-allowlist-2026-10-22` in this header.

  - `string`

  - `"computer-use-2024-10-22"`

  - `"computer-use-2025-01-24"`

  - `"output-128k-2025-02-19"`

  - `"mcp-client-2025-04-04"`

  - `"mcp-client-2025-11-20"`

  - `"dev-full-thinking-2025-05-14"`

  - `"interleaved-thinking-2025-05-14"`

  - `"code-execution-2025-05-22"`

  - `"context-1m-2025-08-07"`

  - `"context-management-2025-06-27"`

  - `"model-context-window-exceeded-2025-08-26"`

  - `"fast-mode-2026-02-01"`

  - `"output-300k-2026-03-24"`

  - `"user-profiles-2026-03-24"`

  - `"user-profiles-2026-08-18"`

  - `"user-profiles-2026-09-04"`

  - `"advisor-tool-2026-03-01"`

  - `"managed-agents-2026-04-01"`

  - `"dreaming-2026-04-21"`

  - `"thinking-token-count-2026-05-13"`

  - `"server-side-fallback-2026-06-01"`

  - `"server-side-fallback-2026-07-01"`

  - `"fallback-credit-2026-06-01"`

  - `"fallback-credit-2026-07-01"`

  - `"agent-memory-2026-07-22"`

  - `"mid-conversation-tool-changes-2026-07-01"`

  - `"compact-2026-01-12"`

  - `"computer-use-2025-11-24"`

  - `"mcp-tunnels-2026-06-22"`

  - `"structured-outputs-2025-11-13"`

  - `"task-budgets-2026-03-13"`

  - `"thinking-display-updates-2026-08-18"`

  - `"mid-conversation-output-config-2026-07-01"`

  - `"thinking-binding-controls-2026-08-01"`

  - `"mid-conversation-system-clear-at-2026-08-21"`

  - `"compact-2026-09-04"`

  - `"inline-tools-2026-09-15"`

  - `"mcp-client-2026-09-15"`

  - `"ce-plugins-2026-09-01"`

  - `"spend-limit-reads-2026-09-26"`

  - `"telemetry-destinations-2026-08-11"`

  - `"webhooks-2026-10-07"`

  - `"admin-user-sign-out-2026-10-08"`

  - `"message-threads-2026-08-12"`

  - `"analytics-usage-cost-2026-08-24"`

  - `"experimental-claude-tag-2026-10-21"`

  - `"admin-ip-allowlist-2026-10-22"`

  - `"ce-claude-code-managed-settings-2026-10-06"`

  - `"ce-connectors-2026-09-16"`

  - `"ce-project-tags-2026-10-09"`

  - `"efs-2026-10-01"`

  - `"google-managed-data-controls-2026-09-01"`

  - `"mcp-client-2026-11-21"`

  - `"platform-efs-attestation-2026-11-05"`

  - `"resumption-2026-10-08"`

  - `"thinking-display-titles-2026-12-01"`

  - `"user-profiles-billing-2026-10-01"`

## Returns

- `BetaIPAllowlist object`

  The organization's IP allowlist.

  - `type: "ip_allowlist"`

    default: ip_allowlist

  - `enforcement: BetaIPAllowlistEnforcement`

    Whether the list is enforced. Read-only: turn enforcement on or off in the organization's settings.

    - `BetaIPAllowlistEnforcementEnabled object`

      The organization's allowlist is enforced.

      - `type: "enabled"`

        default: enabled

      - `admin_access: BetaIPAllowlistAdminAccess`

        Whether people who manage the list may open its settings page from an address outside it, where that page is available. This does not exempt API keys.

        - `BetaIPAllowlistAdminAccessAnyAddress object`

          People who manage the list may open its settings page from any address.

          - `type: "any_address"`

            default: any_address

        - `BetaIPAllowlistAdminAccessListedAddressesOnly object`

          People who manage the list must open its settings page from a listed address.

          - `type: "listed_addresses_only"`

            default: listed_addresses_only

    - `BetaIPAllowlistEnforcementDisabled object`

      The organization's allowlist is not enforced.

      - `type: "disabled"`

        default: disabled

  - `ip_ranges: array of string`

    The allowed ranges in CIDR notation, sorted by their text.

  - `ip_ranges_version: string`

    An opaque version of `ip_ranges`. Send it with a replace, so that the replace cannot overwrite a change made since this read.

## Errors

Any method can also return the general [HTTP errors](https://platform.claude.com/docs/en/api/errors?sdk=http).

Each code below is the value of `error.details.error_code` in the response body.

- `organization_type_not_supported` (HTTP status 400)

  The endpoint does not support the organization's type. Each endpoint's description says which organization types it supports.

- `ip_not_in_allowed_range` (HTTP status 403)

  The organization's IP allowlist is enforced, and the request came from an address outside it or from an unknown address.

- `sandbox_egress_restricted` (HTTP status 403)

  The request came from a Claude sandbox with restricted network access, which is not allowed to make this request. Send it from outside the sandbox, or from a sandbox with unrestricted network access.

## Example

```bash
curl https://api.anthropic.com/v1/organizations/ip_allowlist \
    -H 'anthropic-version: 2026-10-21' \
    -H 'anthropic-beta: admin-ip-allowlist-2026-10-22' \
    -H "Authorization: Bearer $ANTHROPIC_API_KEY"
```

### Response (200)

```json
{
  "enforcement": {
    "admin_access": {
      "type": "any_address"
    },
    "type": "enabled"
  },
  "ip_ranges": [
    "192.0.2.0/24",
    "2001:db8::/48"
  ],
  "ip_ranges_version": "308c1d686d21b8f5ba8ad995ce27a5c68ffb2278b0979e6446406b4fdb02a5ae",
  "type": "ip_allowlist"
}
```