---
title: Get Messages Usage Report
url: https://platform.claude.com/docs/en/api/beta/organization/usage_report/retrieve_messages
---

# Get Messages Usage Report

**GET** `/v1/organizations/usage_report/messages`

[Legacy] Get a report of your organization's Messages API usage, aggregated into time buckets.

This endpoint is part of the legacy Usage and Cost API. For new integrations, use [`GET /v1/organizations/analytics/usage`](https://platform.claude.com/docs/en/api/beta/organization/analytics/usage/list?sdk=http) in the Usage and Cost Analytics API instead. To move an existing integration, see [Migrate from the Usage and Cost API](https://platform.claude.com/docs/en/manage-claude/usage-cost-analytics-api?sdk=http#migrate-from-usage-cost-api).

## Query parameters

- `starting_at: string`

  Time buckets that start on or after this RFC 3339 timestamp will be returned.
  Each time bucket will be snapped to the start of the minute/hour/day in UTC.

  format: date-time

- `"account_ids[]": optional array of string`

  Restrict usage returned to the specified user account ID(s).

- `"api_key_ids[]": optional array of string`

  Restrict usage returned to the specified API key ID(s).

- `bucket_width: optional "1d" or "1h" or "1m"`

  Time granularity of the response data.

  default: 1d

  - `"1d"`

  - `"1h"`

  - `"1m"`

- `"context_window[]": optional array of BetaAnalyticsContextWindow`

  Restrict usage returned to the specified context window(s). See the `context_window` response field for how a request is classified.

  - `"0-200k"`

  - `"200k-1M"`

- `ending_at: optional string`

  Time buckets that end before this RFC 3339 timestamp will be returned.

  format: date-time

- `"group_by[]": optional array of "account_id" or "api_key_id" or "context_window" or 6 more`

  Group by any subset of the available options.

  - `"account_id"`

  - `"api_key_id"`

  - `"context_window"`

  - `"inference_geo"`

  - `"model"`

  - `"service_account_id"`

  - `"service_tier"`

  - `"speed"`

  - `"workspace_id"`

- `"inference_geos[]": optional array of BetaAnalyticsInferenceGeoFilter`

  Restrict usage returned to the specified inference geo(s). Use `not_available` for models that do not support specifying `inference_geo`.

  - `"global"`

  - `"not_available"`

  - `"us"`

- `limit: optional number`

  Maximum number of time buckets to return in the response.

  The default and max limits depend on `bucket_width`:
  • `"1d"`: Default of 7 days, maximum of 31 days
  • `"1h"`: Default of 24 hours, maximum of 168 hours
  • `"1m"`: Default of 60 minutes, maximum of 1440 minutes

- `"models[]": optional array of string`

  Restrict usage returned to the specified model(s).

- `page: optional string`

  Optionally set to the `next_page` token from the previous response.

- `"service_account_ids[]": optional array of string`

  Restrict usage returned to the specified service account ID(s).

- `"service_tiers[]": optional array of BetaAnalyticsServiceTier`

  Restrict usage returned to the specified service tier(s).

  - `"batch"`

  - `"flex"`

  - `"flex_discount"`

  - `"priority"`

  - `"priority_on_demand"`

  - `"standard"`

- `"speeds[]": optional array of "standard" or "fast"`

  Restrict usage returned to the specified speed(s).

  - `"standard"`

  - `"fast"`

- `"workspace_ids[]": optional array of string`

  Restrict usage returned to the specified workspace ID(s).

## Headers

- `"anthropic-version": optional string`

  The version of the Claude API you want to use.

  Read more about versioning and our version history [here](https://platform.claude.com/docs/en/api/versioning?sdk=http).

- `"anthropic-beta": optional array of AnthropicBeta`

  Optional header to specify the beta version(s) you want to use.

  - `string`

  - `"computer-use-2024-10-22"`

  - `"computer-use-2025-01-24"`

  - `"output-128k-2025-02-19"`

  - `"mcp-client-2025-04-04"`

  - `"mcp-client-2025-11-20"`

  - `"dev-full-thinking-2025-05-14"`

  - `"interleaved-thinking-2025-05-14"`

  - `"code-execution-2025-05-22"`

  - `"context-1m-2025-08-07"`

  - `"context-management-2025-06-27"`

  - `"model-context-window-exceeded-2025-08-26"`

  - `"fast-mode-2026-02-01"`

  - `"output-300k-2026-03-24"`

  - `"user-profiles-2026-03-24"`

  - `"user-profiles-2026-08-18"`

  - `"user-profiles-2026-09-04"`

  - `"advisor-tool-2026-03-01"`

  - `"managed-agents-2026-04-01"`

  - `"dreaming-2026-04-21"`

  - `"thinking-token-count-2026-05-13"`

  - `"server-side-fallback-2026-06-01"`

  - `"server-side-fallback-2026-07-01"`

  - `"fallback-credit-2026-06-01"`

  - `"fallback-credit-2026-07-01"`

  - `"agent-memory-2026-07-22"`

  - `"mid-conversation-tool-changes-2026-07-01"`

  - `"compact-2026-01-12"`

  - `"computer-use-2025-11-24"`

  - `"mcp-tunnels-2026-06-22"`

  - `"structured-outputs-2025-11-13"`

  - `"task-budgets-2026-03-13"`

  - `"thinking-display-updates-2026-08-18"`

  - `"mid-conversation-output-config-2026-07-01"`

  - `"thinking-binding-controls-2026-08-01"`

  - `"mid-conversation-system-clear-at-2026-08-21"`

  - `"compact-2026-09-04"`

  - `"inline-tools-2026-09-15"`

  - `"mcp-client-2026-09-15"`

  - `"ce-plugins-2026-09-01"`

  - `"spend-limit-reads-2026-09-26"`

  - `"telemetry-destinations-2026-08-11"`

  - `"webhooks-2026-10-07"`

  - `"admin-user-sign-out-2026-10-08"`

  - `"message-threads-2026-08-12"`

  - `"analytics-usage-cost-2026-08-24"`

  - `"experimental-claude-tag-2026-10-21"`

  - `"admin-ip-allowlist-2026-10-22"`

  - `"ce-claude-code-managed-settings-2026-10-06"`

  - `"ce-connectors-2026-09-16"`

  - `"ce-project-tags-2026-10-09"`

  - `"efs-2026-10-01"`

  - `"google-managed-data-controls-2026-09-01"`

  - `"mcp-client-2026-11-21"`

  - `"platform-efs-attestation-2026-11-05"`

  - `"resumption-2026-10-08"`

  - `"thinking-display-titles-2026-12-01"`

  - `"user-profiles-billing-2026-10-01"`

## Returns

- `BetaMessagesUsageReport object`

  - `data: array of object`

    List of time buckets for this page, oldest first: one per `bucket_width` interval, including intervals with no usage (their `results` list is empty). A page holds at most `limit` buckets.

    - `ending_at: string`

      End of the time bucket (exclusive) in RFC 3339 format.

      format: date-time

    - `results: array of object`

      List of usage items for this time bucket.  There may be multiple items if one or more `group_by[]` parameters are specified.

      - `account_id: string or null`

        ID of the user account that made the request. `null` if not grouping by account or if no user account made the request.

      - `api_key_id: string or null`

        ID of the API key used. `null` if not grouping by API key or if the request did not use an API key, as with usage in the Claude Console or from most Claude Managed Agents sessions.

      - `cache_creation: BetaCacheCreation`

        The number of input tokens for cache creation.

        - `ephemeral_1h_input_tokens: number`

          The number of input tokens used to create the 1 hour cache entry.

          default: 0, minimum: 0

        - `ephemeral_5m_input_tokens: number`

          The number of input tokens used to create the 5 minute cache entry.

          default: 0, minimum: 0

      - `cache_read_input_tokens: number`

        The number of input tokens read from the cache.

      - `context_window: BetaAnalyticsContextWindow or null`

        Context window used. `null` if not grouping by context window.

        A request is classified by comparing its prompt size with its model's own long-context boundary, the same boundary that billing uses. The two values are labels for the two classes, not literal ranges: where a model's boundary is below 200k, a request whose prompt exceeds that boundary is reported under `200k-1M`, and a `0-200k` filter does not return it. Where the report cannot determine a model's boundary, it uses 200k instead. Usage stored before this classification took effect may still be reported under its earlier value, at any `bucket_width`, until it expires. Billed amounts are not affected.

        - `"0-200k"`

        - `"200k-1M"`

      - `inference_geo: BetaAnalyticsInferenceGeoFilter or null`

        Inference geo used matching requests' `inference_geo` parameter if set, otherwise the workspace's `default_inference_geo`.
        For models that do not support specifying `inference_geo` the value is `"not_available"`. Always `null` if not grouping by inference geo.

        - `"global"`

        - `"not_available"`

        - `"us"`

      - `model: string or null`

        Model used. `null` if not grouping by model.

      - `output_tokens: number`

        The number of output tokens generated.

      - `server_tool_use: BetaAnalyticsServerToolUse`

        Server-side tool usage metrics.

        - `web_search_requests: number`

          The number of web search requests made.

      - `service_account_id: string or null`

        ID of the service account that made the request. `null` if not grouping by service account or if no service account made the request. This can be the ID of an Anthropic-managed service account, such as one that runs Claude Managed Agents sessions, which the Service Accounts endpoints do not return.

      - `service_tier: BetaAnalyticsServiceTier or null`

        Service tier used. `null` if not grouping by service tier.

        - `"batch"`

        - `"flex"`

        - `"flex_discount"`

        - `"priority"`

        - `"priority_on_demand"`

        - `"standard"`

      - `speed: "standard" or "fast" or null`

        Speed of the usage. `null` if not grouping by speed.

        - `"standard"`

        - `"fast"`

      - `uncached_input_tokens: number`

        The number of uncached input tokens processed.

      - `workspace_id: string or null`

        ID of the Workspace used. `null` if not grouping by workspace or for the default workspace.

    - `starting_at: string`

      Start of the time bucket (inclusive) in RFC 3339 format.

      format: date-time

  - `has_more: boolean`

    Indicates if there are more results.

  - `next_page: string or null`

    Opaque cursor for the next page, or `null` when `has_more` is false. Pass it as the `page` parameter in the next request.

## Example

```bash
curl -G https://api.anthropic.com/v1/organizations/usage_report/messages \
    -H 'anthropic-version: 2026-10-21' \
    -H "Authorization: Bearer $ANTHROPIC_API_KEY" \
    -d 'starting_at=2024-10-30T23:58:27.427722Z'
```

### Response (200)

```json
{
  "data": [
    {
      "ending_at": "2025-08-02T00:00:00Z",
      "results": [
        {
          "account_id": "user_01WxYzAbCdEfGhJkMnPqRsTu",
          "api_key_id": "apikey_01BcDeFgHjKmNpQrStUvWxYz",
          "cache_creation": {
            "ephemeral_1h_input_tokens": 0,
            "ephemeral_5m_input_tokens": 0
          },
          "cache_read_input_tokens": 200,
          "context_window": "0-200k",
          "inference_geo": "global",
          "model": "claude-opus-5-5",
          "output_tokens": 500,
          "server_tool_use": {
            "web_search_requests": 10
          },
          "service_account_id": "svac_01Hk3R9TWxq7CfQak00OiVw4",
          "service_tier": "standard",
          "speed": "standard",
          "uncached_input_tokens": 1500,
          "workspace_id": "wrkspc_01AbCdEfGhJkLmNpQrStUvWx"
        }
      ],
      "starting_at": "2025-08-01T00:00:00Z"
    }
  ],
  "has_more": true,
  "next_page": "page_MjAyNS0wNS0xNFQwMDowMDowMFo="
}
```

## Example (Google Cloud, Anthropic managed)

```bash
curl -G https://claude.googleapis.com/v1/projects/$ANTHROPIC_GOOGLE_CLOUD_PROJECT/locations/global/claudeOrganization/invoke/v1/organizations/usage_report/messages \
    -H 'anthropic-version: 2026-10-21' \
    -H "Authorization: Bearer $(gcloud auth application-default print-access-token)" \
    -d 'starting_at=2024-10-30T23:58:27.427722Z'
```