---
title: Get Organization Webhook Endpoint
url: https://platform.claude.com/docs/en/api/beta/organization/webhooks/retrieve
---

# Get Organization Webhook Endpoint

**GET** `/v1/organizations/webhooks/{webhook_endpoint_id}`

Retrieve an organization webhook endpoint by ID.

Every request must include the beta header `anthropic-beta: webhooks-2026-10-07`. A request without it returns `404`, exactly as if this API did not exist. Anthropic turns organization webhook endpoints on for each organization; until yours is on, requests also return `404`. Organization webhook endpoints are in beta and are not available to organizations with HIPAA readiness enabled.

## Path parameters

- `webhook_endpoint_id: string`

  ID of the webhook endpoint.

  maxLength: 2048

## Headers

- `"anthropic-version": optional string`

  The version of the Claude API you want to use.

  Read more about versioning and our version history [here](https://platform.claude.com/docs/en/api/versioning?sdk=http).

- `"anthropic-beta": array of AnthropicBeta`

  This endpoint is in beta: requests must send `webhooks-2026-10-07` in this header.

  - `string`

  - `"computer-use-2024-10-22"`

  - `"computer-use-2025-01-24"`

  - `"output-128k-2025-02-19"`

  - `"mcp-client-2025-04-04"`

  - `"mcp-client-2025-11-20"`

  - `"dev-full-thinking-2025-05-14"`

  - `"interleaved-thinking-2025-05-14"`

  - `"code-execution-2025-05-22"`

  - `"context-1m-2025-08-07"`

  - `"context-management-2025-06-27"`

  - `"model-context-window-exceeded-2025-08-26"`

  - `"fast-mode-2026-02-01"`

  - `"output-300k-2026-03-24"`

  - `"user-profiles-2026-03-24"`

  - `"user-profiles-2026-08-18"`

  - `"user-profiles-2026-09-04"`

  - `"advisor-tool-2026-03-01"`

  - `"managed-agents-2026-04-01"`

  - `"dreaming-2026-04-21"`

  - `"thinking-token-count-2026-05-13"`

  - `"server-side-fallback-2026-06-01"`

  - `"server-side-fallback-2026-07-01"`

  - `"fallback-credit-2026-06-01"`

  - `"fallback-credit-2026-07-01"`

  - `"agent-memory-2026-07-22"`

  - `"mid-conversation-tool-changes-2026-07-01"`

  - `"compact-2026-01-12"`

  - `"computer-use-2025-11-24"`

  - `"mcp-tunnels-2026-06-22"`

  - `"structured-outputs-2025-11-13"`

  - `"task-budgets-2026-03-13"`

  - `"thinking-display-updates-2026-08-18"`

  - `"mid-conversation-output-config-2026-07-01"`

  - `"thinking-binding-controls-2026-08-01"`

  - `"mid-conversation-system-clear-at-2026-08-21"`

  - `"compact-2026-09-04"`

  - `"inline-tools-2026-09-15"`

  - `"mcp-client-2026-09-15"`

  - `"ce-plugins-2026-09-01"`

  - `"spend-limit-reads-2026-09-26"`

  - `"telemetry-destinations-2026-08-11"`

  - `"webhooks-2026-10-07"`

  - `"admin-user-sign-out-2026-10-08"`

  - `"message-threads-2026-08-12"`

  - `"analytics-usage-cost-2026-08-24"`

  - `"experimental-claude-tag-2026-10-21"`

  - `"admin-ip-allowlist-2026-10-22"`

  - `"ce-claude-code-managed-settings-2026-10-06"`

  - `"ce-connectors-2026-09-16"`

  - `"ce-project-tags-2026-10-09"`

  - `"efs-2026-10-01"`

  - `"google-managed-data-controls-2026-09-01"`

  - `"mcp-client-2026-11-21"`

  - `"platform-efs-attestation-2026-11-05"`

  - `"resumption-2026-10-08"`

  - `"thinking-display-titles-2026-12-01"`

  - `"user-profiles-billing-2026-10-01"`

## Returns

- `BetaOrganizationWebhookEndpoint object`

  A webhook endpoint that belongs to the organization rather than to one of
  its workspaces.

  - `id: string`

    ID of the webhook endpoint.

  - `created_at: string`

    When the endpoint was created, in RFC 3339 format.

    format: date-time

  - `description: string`

    Notes about the endpoint. An empty string when none were given.

  - `disabled_reason: string`

    Why Anthropic disabled the endpoint automatically. An empty string when the endpoint is enabled, or when you disabled it.

  - `enabled_events: array of "external_key.failed" or "external_key.recovered" or "external_storage.failed" or 4 more`

    The event types delivered to the endpoint.

    - `"external_key.failed"`

    - `"external_key.recovered"`

    - `"external_storage.failed"`

    - `"external_storage.recovered"`

    - `"user_profile.enforcement_action_opened"`

    - `"user_profile.enforcement_action_resolved"`

    - `"user_profile.program_status_updated"`

  - `name: string`

    A short label for the endpoint. An empty string when none was given.

  - `state: BetaOrganizationWebhookEndpointState`

    Whether deliveries are sent to the endpoint.

    - `"disabled"`

    - `"enabled"`

  - `updated_at: string`

    When the endpoint was last changed, in RFC 3339 format.

    format: date-time

  - `url: string`

    The HTTPS URL that deliveries are sent to.

## Example

```bash
curl https://api.anthropic.com/v1/organizations/webhooks/$WEBHOOK_ENDPOINT_ID \
    -H 'anthropic-version: 2026-10-21' \
    -H 'anthropic-beta: webhooks-2026-10-07' \
    -H "Authorization: Bearer $ANTHROPIC_API_KEY"
```

### Response (200)

```json
{
  "id": "id",
  "created_at": "2019-12-27T18:11:19.117Z",
  "description": "description",
  "disabled_reason": "disabled_reason",
  "enabled_events": [
    "external_key.failed"
  ],
  "name": "name",
  "state": "disabled",
  "updated_at": "2019-12-27T18:11:19.117Z",
  "url": "url"
}
```