---
title: Get Per-User Cost
url: https://platform.claude.com/docs/en/api/beta/organization/analytics/user_cost_report/list
---

# Get Per-User Cost

**GET** `/v1/organizations/analytics/user_cost_report`

[Legacy] Get per-user cost in USD across a date range.

Returns cost per user, ranked by spend; `group_by[]` or `bucket_width` splits a user across several rows. Use this to see which users account for the most cost. Only cost attributed to a user account is included, so cost with no user account, such as Code Review usage and Claude Tag usage in Slack channels, is left out. Claude Tag one-to-one direct messages are included, with product `claude-tag`, only for members who have connected a Claude account. To see all cost by product, call `GET /v1/organizations/analytics/cost_report` with `group_by[]=product`. Available to organizations on a Claude Enterprise plan. Requires an API key with the `read:analytics` scope.

This endpoint is one of the legacy Claude Enterprise usage and cost reports. For new integrations, use [`GET /v1/organizations/analytics/cost`](https://platform.claude.com/docs/en/api/beta/organization/analytics/cost/list?sdk=http) in the Usage and Cost Analytics API instead. To move an existing integration, see [Migrate from the Claude Enterprise usage and cost reports](https://platform.claude.com/docs/en/manage-claude/usage-cost-analytics-api?sdk=http#migrate-from-enterprise-analytics-reports).

## Query parameters

- `starting_at: string`

  Start of range, inclusive. RFC 3339 tz-aware. Must be no earlier than 2026-01-01T00:00:00Z and, on the first page, on a UTC day no more than 456 days before the current UTC day.

  format: date-time

- `bucket_width: optional "1d" or "1h" or "1m"`

  Time-bucket granularity. When set, each row's `starting_at` and `ending_at` are populated and one actor may span several rows (one per time bucket with usage). The time bucket counts toward `limit`, so one page can return multiple rows for the same actor. `ending_at` is required when `bucket_width` is set, and with `bucket_width="1m"` the range may span at most 24 hours. When omitted, each row aggregates the requested range with `starting_at` and `ending_at` each rounded down to the hour.

  - `"1d"`

  - `"1h"`

  - `"1m"`

- `"claude_tag_categories[]": optional array of BetaAnalyticsClaudeTagCategory`

  Filter to Claude Tag (Claude in Slack) usage in specific spend categories. Usage with no category never matches. Use `group_by[]=claude_tag_category` to break out per-category values.

  maxItems: 100

  - `"dm"`

  - `"engaged"`

  - `"monitoring"`

  - `"proactive"`

  - `"scheduled"`

- `"claude_tag_user_ids[]": optional array of string`

  Filter to Claude Tag (Claude in Slack) usage attributed to specific Slack users, by Slack user ID (for example `U0123ABCDEF`), not claude.ai user ID. Usage that is not Claude Tag, and Claude Tag usage not attributed to a single user, never matches. Use `group_by[]=claude_tag_user_id` to break out per-user values.

  maxItems: 100

- `"context_windows[]": optional array of BetaAnalyticsContextWindow`

  Filter to specific context-window pricing tiers. Use `group_by[]=context_window` to break out per-tier values.

  maxItems: 100

  - `"0-200k"`

  - `"200k-1M"`

- `ending_at: optional string`

  End of range, exclusive. When omitted, defaults to the earlier of now and `starting_at` + 31 days. The range may span at most 31 days. A `starting_at` or `ending_at` in the last second of a minute, such as 23:59:59, counts as the start of the next minute.

  format: date-time

- `exclude_deleted_users: optional boolean`

  If true, omit rows for users who are deleted (`deleted: true`). A page may contain fewer than `limit` rows; use `has_more` and `next_page` to paginate as usual.

  default: false

- `"group_by[]": optional array of "claude_tag_category" or "claude_tag_user_id" or "context_window" or 8 more`

  Break each actor's row out by the given dimensions. Accepts the same values as the bucketed `/cost_report` endpoint. The `product`, `model`, `context_window`, `inference_geo`, and `speed` dimensions — and the time bucket, when `bucket_width` is set — count toward `limit`. `cost_type` and `token_type` do not: `cost_type` returns one row per cost component (tokens, web search, code execution); `token_type` returns one row per token type, each with `cost_type: "tokens"`; combining both returns the per-token-type rows plus the web-search and code-execution rows. A page can therefore contain more rows than `limit` when `cost_type` or `token_type` is requested.

  maxItems: 100

  - `"claude_tag_category"`

  - `"claude_tag_user_id"`

  - `"context_window"`

  - `"cost_type"`

  - `"inference_geo"`

  - `"model"`

  - `"product"`

  - `"rbac_group_id"`

  - `"slack_channel_id"`

  - `"speed"`

  - `"token_type"`

- `"inference_geos[]": optional array of BetaAnalyticsInferenceGeoFilter`

  Filter to specific inference regions. `not_available` matches rows where the region is unset. Use `group_by[]=inference_geo` to break out per-region values.

  maxItems: 100

  - `"global"`

  - `"not_available"`

  - `"us"`

- `limit: optional number`

  Number of rows per page (1-1000, default 20). One row per actor unless `group_by[]` or `bucket_width` splits an actor across rows; `cost_type`/`token_type` fan-out rows (cost endpoint only) are the exception — they do not count toward this limit, so `data` can exceed it.

  default: 20, minimum: 1, maximum: 1000

- `"models[]": optional array of string`

  Models to include. Defaults to all models. Use `group_by[]=model` to break out per-model values.

  maxItems: 100

- `order: optional "asc" or "desc"`

  Sort direction. Defaults to `desc`.

  default: desc

  - `"asc"`

  - `"desc"`

- `order_by: optional "amount" or "list_amount"`

  Metric to rank actors by. Defaults to `amount`.

  default: amount

  - `"amount"`

  - `"list_amount"`

- `page: optional string`

  Opaque cursor from a previous response's `next_page` field.

- `"products[]": optional array of BetaAnalyticsProductFilter`

  Product surfaces to include. Defaults to all products.

  maxItems: 100

  - `"chat"`

  - `"chat_cowork_unified"`

  - `"claude-tag"`

  - `"claude_code"`

  - `"claude_design"`

  - `"claude_in_chrome"`

  - `"claude_meetings"`

  - `"cowork"`

  - `"office_agent"`

  - `"science"`

- `"rbac_group_ids[]": optional array of string`

  Filter to usage attributed to specific RBAC groups. Accepts tagged RBAC group IDs (`rbac_group_...`) or bare group UUIDs. A row matches when the user belonged to any of the listed groups on the (UTC) day the usage occurred; usage with no group attribution never matches.

  maxItems: 100

- `"slack_channel_ids[]": optional array of string`

  Filter to usage originating from specific Slack channels. Use `group_by[]=slack_channel_id` to break out per-channel values.

  maxItems: 100

- `"speeds[]": optional array of "fast" or "standard"`

  Filter to fast or standard inference mode. Use `group_by[]=speed` to break out per-mode values.

  maxItems: 100

  - `"fast"`

  - `"standard"`

- `"user_ids[]": optional array of string`

  Filter to specific users by tagged user ID.

  maxItems: 100

## Headers

- `"anthropic-version": optional string`

  The version of the Claude API you want to use.

  Read more about versioning and our version history [here](https://platform.claude.com/docs/en/api/versioning?sdk=http).

## Returns

- `data: array of BetaAnalyticsCostUsersItem`

  Rows for this page, ranked by `order_by` in the `order` direction. One row per user, or several per user when `group_by[]` or `bucket_width` breaks that user's usage or cost out across rows. Rows split out by `cost_type` or `token_type` (cost endpoint only) stay adjacent and are ranked as one unit.

  - `actor: BetaAnalyticsUserActor`

    The user this row's usage or cost is attributed to. Always a `user_actor`.

    - `BetaAnalyticsUserActor object`

      - `type: "user_actor"`

        Actor type. Always `"user_actor"`.

      - `deleted: boolean`

        True when the account has been deleted, or when the user is no longer a member of the organization or its associated organizations (for example, their membership was removed or they were deprovisioned via your identity provider). `email_address` and `name` follow the rules described on those fields. The `user_id` is still populated for reconciliation.

      - `email_address: string or null`

        The user's email address, including for most users who are no longer members of the organization or its associated organizations. Null when the account has been deleted and for system-minted service accounts, which have no person's mailbox behind them (check `name`). Can also be withheld (null) for a user who is no longer a member.

      - `name: string or null`

        The user's full name. Null when the user has not set a name. Returns `"Deleted User"` when the account itself has been deleted, or when the user is no longer a member of the organization or its associated organizations and the organization has chosen to hide the names of removed users. Otherwise, the name stays populated for removed users, unless `email_address` is withheld. The name is then null too. Rows for system-minted service accounts render the service name (for example, `"Claude Security"`) or null.

      - `user_id: string`

        Tagged user ID.

  - `amount: string`

    Amount (post-discount, pre-credit) in fractional cents (minor units).

  - `claude_tag_category: BetaAnalyticsClaudeTagCategory or null`

    Claude Tag (Claude in Slack) spend category: `engaged` (a person addressed Claude in a channel or thread), `proactive` (Claude responded without being addressed), `scheduled` (a scheduled routine ran), `monitoring` (Claude watching a channel it was asked to monitor), or `dm` (direct messages with Claude). Populated only when `claude_tag_category` is in `group_by[]`; null for usage that is not Claude Tag. New categories may be added over time.

    - `"dm"`

    - `"engaged"`

    - `"monitoring"`

    - `"proactive"`

    - `"scheduled"`

  - `claude_tag_user_id: string or null`

    Slack user ID (for example `U0123ABCDEF`) of the member the Claude Tag (Claude in Slack) usage is attributed to, not a claude.ai user ID. Populated only when `claude_tag_user_id` is in `group_by[]`; null for usage that is not Claude Tag and for Claude Tag usage that is not attributed to a single user (for example `monitoring`, and `proactive` usage Claude initiated), so per-user rows can sum to less than the Claude Tag total. Cannot be combined with `group_by[]=rbac_group_id` or the `rbac_group_ids[]` filter.

  - `context_window: BetaAnalyticsContextWindow or null`

    Context-window pricing tier of the usage or cost. Null unless `context_window` is in `group_by[]`; it can also be null on grouped rows with no context-window tier, such as code execution.

    - `"0-200k"`

    - `"200k-1M"`

  - `cost_type: BetaAnalyticsCostType or null`

    Cost component breakdown; null when returning the combined total.

    - `"code_execution"`

    - `"tokens"`

    - `"web_search"`

  - `currency: string`

    Currency code for the cost amount. Currently always `"USD"`.

    default: USD

  - `ending_at: string or null`

    End of the row's UTC time bucket (exclusive), as an RFC 3339 timestamp; equal to `starting_at` plus one `bucket_width`. Null unless `bucket_width` is set.

    format: date-time

  - `inference_geo: "global" or "us" or null`

    Inference region of the usage or cost. Null unless `inference_geo` is in `group_by[]`; it can also be null on grouped rows where the region is not set (the rows that `inference_geos[]=not_available` matches).

    - `"global"`

    - `"us"`

  - `list_amount: string`

    List-price amount (pre-discount) in fractional cents.

  - `model: string or null`

    Model that produced the usage or cost, as a model name in the form the `models[]` filter accepts (for example, `claude-opus-5-5`). Null unless `model` is in `group_by[]`; it can also be null on grouped rows whose usage or cost is not attributed to a specific model, such as code execution or some flat fees.

  - `product: string or null`

    Product surface that produced the usage or cost. Null unless product is in `group_by[]`; it can also be null on grouped rows whose usage cannot be attributed to a known surface. Values include `chat`, `claude_code`, `cowork`, `office_agent`, `claude_in_chrome`, `claude_design`, `claude-tag`, `chat_cowork_unified`, `claude_meetings`, and `science`. `claude-tag` is Claude Tag, the Claude product in Slack. `chat_cowork_unified` is Chat and Cowork unified, Cowork's features inside claude.ai chat: chat and Cowork usage by a member who has it turned on is reported under this value instead of `chat` or `cowork`. It is accepted as a filter only where Chat and Cowork unified is available. `claude_meetings` is work that Claude Meetings runs for the organization rather than for a user account. Some of that work is reported under `claude_code` instead, including work from before the organization's reports began to show `claude_meetings`. Other Claude Meetings usage, such as Claude using a member's connectors in a meeting, is reported as a member's own usage and not under `claude_meetings`. `science` is Claude Science. Use of the Claude Science plugin in chat and Cowork can be reported under `chat`, `cowork`, or `chat_cowork_unified` instead. `cc_security_autopatch` is work that Claude Security runs for the organization. Some unattributed usage is reported as "other".

  - `rbac_group_id: string or null`

    RBAC group (team) the usage is attributed to, in the public tagged `rbac_group_...` spelling — the same spelling the activity resources use for this key, so the same team has one id across resources and it round-trips as an `rbac_group_ids[]` filter value. Populated only when `rbac_group_id` is in `group_by[]`. Any-membership semantics: a user in several groups contributes their full usage to each of those groups' rows, so the named-group rows overlap and their sum can exceed the org total. A null value is the single unassigned row: users in no group on that (UTC) day. For the true org total, run the same query without `group_by[]`.

  - `requests: number or null`

    Number of API requests in this row's scope. Null when `group_by` includes `cost_type` or `token_type` (the count has no per-component attribution; read it from the ungrouped response). For sandbox / code-execution events, this counts execution spans rather than HTTP requests (these rows surface with `product: null`).

  - `slack_channel_id: string or null`

    Slack channel the usage originated from. Populated only when `slack_channel_id` is in `group_by[]`; null for usage outside Slack, for some Claude Tag usage that has no channel recorded, and for usage recorded before channel attribution was enabled.

  - `speed: "fast" or "standard" or null`

    Inference speed mode of the usage or cost: `fast` or `standard`. Null unless `speed` is in `group_by[]`.

    - `"fast"`

    - `"standard"`

  - `starting_at: string or null`

    Start of the row's UTC time bucket (inclusive), as an RFC 3339 timestamp. Null unless `bucket_width` is set; without `bucket_width`, each row aggregates the requested range with `starting_at` and `ending_at` each rounded down to the hour.

    format: date-time

  - `token_type: BetaAnalyticsTokenType or null`

    Token type when `cost_type` is `tokens`; null otherwise.

    - `"cache_creation.ephemeral_1h_input_tokens"`

    - `"cache_creation.ephemeral_5m_input_tokens"`

    - `"cache_read_input_tokens"`

    - `"output_tokens"`

    - `"uncached_input_tokens"`

- `data_refreshed_at: string or null`

  RFC 3339 timestamp of the export this response was served from. Null when no export yet covers any part of the requested range, in which case `data` is empty. Data beyond this watermark is incomplete; for stable results, set `ending_at` to this value or earlier. Data is typically refreshed every 4 hours. Values can be revised as late events arrive and reconciliation runs, until about 7 days after the end of the calendar month the usage falls in; for example, values for October 1 can change until about November 7.

  format: date-time

- `has_more: boolean`

  Whether another page is available. When true, pass `next_page` as the `page` parameter to fetch it.

- `next_page: string or null`

  Opaque cursor for the next page, or null when `has_more` is false. Pass it as the `page` parameter, keeping the other parameters unchanged. A cursor can expire after the underlying data refreshes; the request then returns HTTP 410 and pagination must restart from the first page.

- `organization_id: string`

  ID of the Organization.

## Example

```bash
curl -G https://api.anthropic.com/v1/organizations/analytics/user_cost_report \
    -H 'anthropic-version: 2026-10-21' \
    -H "Authorization: Bearer $ANTHROPIC_API_KEY" \
    -d 'starting_at=2026-09-01T00:00:00Z'
```

### Response (200)

```json
{
  "data": [
    {
      "actor": {
        "deleted": true,
        "email_address": "jane@example.com",
        "name": "Jane Smith",
        "type": "user_actor",
        "user_id": "user_01AbCdEfGhIjKlMnOpQrSt"
      },
      "amount": "41280.000000",
      "claude_tag_category": "dm",
      "claude_tag_user_id": "U0123ABCDEF",
      "context_window": "0-200k",
      "cost_type": "code_execution",
      "currency": "USD",
      "ending_at": "2019-12-27T18:11:19.117Z",
      "inference_geo": "global",
      "list_amount": "51600.000000",
      "model": "claude-opus-5-5",
      "product": "chat",
      "rbac_group_id": "rbac_group_012rppKaSVsmTo6NqRDXQXNF",
      "requests": 128,
      "slack_channel_id": "C0123ABCDEF",
      "speed": "fast",
      "starting_at": "2019-12-27T18:11:19.117Z",
      "token_type": "cache_creation.ephemeral_1h_input_tokens"
    }
  ],
  "data_refreshed_at": "2019-12-27T18:11:19.117Z",
  "has_more": true,
  "next_page": "next_page",
  "organization_id": "org_013FP9SaFPBg7Kw7fetjn6cF"
}
```