---
title: Get Per-User Token Usage
url: https://platform.claude.com/docs/en/api/beta/organization/analytics/user_usage_report/list
---

# Get Per-User Token Usage

**GET** `/v1/organizations/analytics/user_usage_report`

[Legacy] Get per-user token usage across a date range.

Returns usage per user, ranked by the chosen token metric; `group_by[]` or `bucket_width` splits a user across several rows. Use this to see which users consume the most tokens. Only usage attributed to a user account is included, so usage with no user account, such as Code Review usage and Claude Tag usage in Slack channels, is left out. Claude Tag one-to-one direct messages are included, with product `claude-tag`, only for members who have connected a Claude account. To see all usage by product, call `GET /v1/organizations/analytics/usage_report` with `group_by[]=product`. Available to organizations on a Claude Enterprise plan. Requires an API key with the `read:analytics` scope.

This endpoint is one of the legacy Claude Enterprise usage and cost reports. For new integrations, use [`GET /v1/organizations/analytics/usage`](https://platform.claude.com/docs/en/api/beta/organization/analytics/usage/list?sdk=http) in the Usage and Cost Analytics API instead. To move an existing integration, see [Migrate from the Claude Enterprise usage and cost reports](https://platform.claude.com/docs/en/manage-claude/usage-cost-analytics-api?sdk=http#migrate-from-enterprise-analytics-reports).

## Query parameters

- `starting_at: string`

  Start of range, inclusive. RFC 3339 tz-aware. Must be no earlier than 2026-01-01T00:00:00Z and, on the first page, on a UTC day no more than 456 days before the current UTC day.

  format: date-time

- `bucket_width: optional "1d" or "1h" or "1m"`

  Time-bucket granularity. When set, each row's `starting_at` and `ending_at` are populated and one actor may span several rows (one per time bucket with usage). The time bucket counts toward `limit`, so one page can return multiple rows for the same actor. `ending_at` is required when `bucket_width` is set, and with `bucket_width="1m"` the range may span at most 24 hours. When omitted, each row aggregates the requested range with `starting_at` and `ending_at` each rounded down to the hour.

  - `"1d"`

  - `"1h"`

  - `"1m"`

- `"claude_tag_categories[]": optional array of BetaAnalyticsClaudeTagCategory`

  Filter to Claude Tag (Claude in Slack) usage in specific spend categories. Usage with no category never matches. Use `group_by[]=claude_tag_category` to break out per-category values.

  maxItems: 100

  - `"dm"`

  - `"engaged"`

  - `"monitoring"`

  - `"proactive"`

  - `"scheduled"`

- `"claude_tag_user_ids[]": optional array of string`

  Filter to Claude Tag (Claude in Slack) usage attributed to specific Slack users, by Slack user ID (for example `U0123ABCDEF`), not claude.ai user ID. Usage that is not Claude Tag, and Claude Tag usage not attributed to a single user, never matches. Use `group_by[]=claude_tag_user_id` to break out per-user values.

  maxItems: 100

- `"context_windows[]": optional array of BetaAnalyticsContextWindow`

  Filter to specific context-window pricing tiers. Use `group_by[]=context_window` to break out per-tier values.

  maxItems: 100

  - `"0-200k"`

  - `"200k-1M"`

- `ending_at: optional string`

  End of range, exclusive. When omitted, defaults to the earlier of now and `starting_at` + 31 days. The range may span at most 31 days. A `starting_at` or `ending_at` in the last second of a minute, such as 23:59:59, counts as the start of the next minute.

  format: date-time

- `exclude_deleted_users: optional boolean`

  If true, omit rows for users who are deleted (`deleted: true`). A page may contain fewer than `limit` rows; use `has_more` and `next_page` to paginate as usual.

  default: false

- `"group_by[]": optional array of "claude_tag_category" or "claude_tag_user_id" or "context_window" or 6 more`

  Break each actor's row out by the given dimensions. Accepts the same values as the bucketed `/usage_report` endpoint. `limit` bounds (actor × time bucket × dimension) rows — with dimensions or `bucket_width` present, one actor may span several rows.

  maxItems: 100

  - `"claude_tag_category"`

  - `"claude_tag_user_id"`

  - `"context_window"`

  - `"inference_geo"`

  - `"model"`

  - `"product"`

  - `"rbac_group_id"`

  - `"slack_channel_id"`

  - `"speed"`

- `"inference_geos[]": optional array of BetaAnalyticsInferenceGeoFilter`

  Filter to specific inference regions. `not_available` matches rows where the region is unset. Use `group_by[]=inference_geo` to break out per-region values.

  maxItems: 100

  - `"global"`

  - `"not_available"`

  - `"us"`

- `limit: optional number`

  Number of rows per page (1-1000, default 20). One row per actor unless `group_by[]` or `bucket_width` splits an actor across rows; `cost_type`/`token_type` fan-out rows (cost endpoint only) are the exception — they do not count toward this limit, so `data` can exceed it.

  default: 20, minimum: 1, maximum: 1000

- `"models[]": optional array of string`

  Models to include. Defaults to all models. Use `group_by[]=model` to break out per-model values.

  maxItems: 100

- `order: optional "asc" or "desc"`

  Sort direction. Defaults to `desc`.

  default: desc

  - `"asc"`

  - `"desc"`

- `order_by: optional "output_tokens" or "requests" or "total_tokens" or "uncached_input_tokens"`

  Metric to rank actors by. Defaults to `total_tokens`.

  default: total_tokens

  - `"output_tokens"`

  - `"requests"`

  - `"total_tokens"`

  - `"uncached_input_tokens"`

- `page: optional string`

  Opaque cursor from a previous response's `next_page` field.

- `"products[]": optional array of BetaAnalyticsProductFilter`

  Product surfaces to include. Defaults to all products.

  maxItems: 100

  - `"chat"`

  - `"chat_cowork_unified"`

  - `"claude-tag"`

  - `"claude_code"`

  - `"claude_design"`

  - `"claude_in_chrome"`

  - `"claude_meetings"`

  - `"cowork"`

  - `"office_agent"`

  - `"science"`

- `"rbac_group_ids[]": optional array of string`

  Filter to usage attributed to specific RBAC groups. Accepts tagged RBAC group IDs (`rbac_group_...`) or bare group UUIDs. A row matches when the user belonged to any of the listed groups on the (UTC) day the usage occurred; usage with no group attribution never matches.

  maxItems: 100

- `"slack_channel_ids[]": optional array of string`

  Filter to usage originating from specific Slack channels. Use `group_by[]=slack_channel_id` to break out per-channel values.

  maxItems: 100

- `"speeds[]": optional array of "fast" or "standard"`

  Filter to fast or standard inference mode. Use `group_by[]=speed` to break out per-mode values.

  maxItems: 100

  - `"fast"`

  - `"standard"`

- `"user_ids[]": optional array of string`

  Filter to specific users by tagged user ID.

  maxItems: 100

## Headers

- `"anthropic-version": optional string`

  The version of the Claude API you want to use.

  Read more about versioning and our version history [here](https://platform.claude.com/docs/en/api/versioning?sdk=http).

## Returns

- `data: array of BetaAnalyticsUsageUsersItem`

  Rows for this page, ranked by `order_by` in the `order` direction. One row per user, or several per user when `group_by[]` or `bucket_width` breaks that user's usage or cost out across rows. Rows split out by `cost_type` or `token_type` (cost endpoint only) stay adjacent and are ranked as one unit.

  - `actor: BetaAnalyticsUserActor`

    The user this row's usage or cost is attributed to. Always a `user_actor`.

    - `BetaAnalyticsUserActor object`

      - `type: "user_actor"`

        Actor type. Always `"user_actor"`.

      - `deleted: boolean`

        True when the account has been deleted, or when the user is no longer a member of the organization or its associated organizations (for example, their membership was removed or they were deprovisioned via your identity provider). `email_address` and `name` follow the rules described on those fields. The `user_id` is still populated for reconciliation.

      - `email_address: string or null`

        The user's email address, including for most users who are no longer members of the organization or its associated organizations. Null when the account has been deleted and for system-minted service accounts, which have no person's mailbox behind them (check `name`). Can also be withheld (null) for a user who is no longer a member.

      - `name: string or null`

        The user's full name. Null when the user has not set a name. Returns `"Deleted User"` when the account itself has been deleted, or when the user is no longer a member of the organization or its associated organizations and the organization has chosen to hide the names of removed users. Otherwise, the name stays populated for removed users, unless `email_address` is withheld. The name is then null too. Rows for system-minted service accounts render the service name (for example, `"Claude Security"`) or null.

      - `user_id: string`

        Tagged user ID.

  - `cache_creation: BetaCacheCreation`

    The number of input tokens for cache creation.

    - `ephemeral_1h_input_tokens: number`

      The number of input tokens used to create the 1 hour cache entry.

      default: 0, minimum: 0

    - `ephemeral_5m_input_tokens: number`

      The number of input tokens used to create the 5 minute cache entry.

      default: 0, minimum: 0

  - `cache_read_input_tokens: number`

    The number of input tokens read from the cache.

  - `claude_tag_category: BetaAnalyticsClaudeTagCategory or null`

    Claude Tag (Claude in Slack) spend category: `engaged` (a person addressed Claude in a channel or thread), `proactive` (Claude responded without being addressed), `scheduled` (a scheduled routine ran), `monitoring` (Claude watching a channel it was asked to monitor), or `dm` (direct messages with Claude). Populated only when `claude_tag_category` is in `group_by[]`; null for usage that is not Claude Tag. New categories may be added over time.

    - `"dm"`

    - `"engaged"`

    - `"monitoring"`

    - `"proactive"`

    - `"scheduled"`

  - `claude_tag_user_id: string or null`

    Slack user ID (for example `U0123ABCDEF`) of the member the Claude Tag (Claude in Slack) usage is attributed to, not a claude.ai user ID. Populated only when `claude_tag_user_id` is in `group_by[]`; null for usage that is not Claude Tag and for Claude Tag usage that is not attributed to a single user (for example `monitoring`, and `proactive` usage Claude initiated), so per-user rows can sum to less than the Claude Tag total. Cannot be combined with `group_by[]=rbac_group_id` or the `rbac_group_ids[]` filter.

  - `context_window: BetaAnalyticsContextWindow or null`

    Context-window pricing tier of the usage or cost. Null unless `context_window` is in `group_by[]`; it can also be null on grouped rows with no context-window tier, such as code execution.

    - `"0-200k"`

    - `"200k-1M"`

  - `ending_at: string or null`

    End of the row's UTC time bucket (exclusive), as an RFC 3339 timestamp; equal to `starting_at` plus one `bucket_width`. Null unless `bucket_width` is set.

    format: date-time

  - `inference_geo: "global" or "us" or null`

    Inference region of the usage or cost. Null unless `inference_geo` is in `group_by[]`; it can also be null on grouped rows where the region is not set (the rows that `inference_geos[]=not_available` matches).

    - `"global"`

    - `"us"`

  - `model: string or null`

    Model that produced the usage or cost, as a model name in the form the `models[]` filter accepts (for example, `claude-opus-5-5`). Null unless `model` is in `group_by[]`; it can also be null on grouped rows whose usage or cost is not attributed to a specific model, such as code execution or some flat fees.

  - `output_tokens: number`

    The number of output tokens generated.

  - `product: string or null`

    Product surface that produced the usage or cost. Null unless product is in `group_by[]`; it can also be null on grouped rows whose usage cannot be attributed to a known surface. Values include `chat`, `claude_code`, `cowork`, `office_agent`, `claude_in_chrome`, `claude_design`, `claude-tag`, `chat_cowork_unified`, `claude_meetings`, and `science`. `claude-tag` is Claude Tag, the Claude product in Slack. `chat_cowork_unified` is Chat and Cowork unified, Cowork's features inside claude.ai chat: chat and Cowork usage by a member who has it turned on is reported under this value instead of `chat` or `cowork`. It is accepted as a filter only where Chat and Cowork unified is available. `claude_meetings` is work that Claude Meetings runs for the organization rather than for a user account. Some of that work is reported under `claude_code` instead, including work from before the organization's reports began to show `claude_meetings`. Other Claude Meetings usage, such as Claude using a member's connectors in a meeting, is reported as a member's own usage and not under `claude_meetings`. `science` is Claude Science. Use of the Claude Science plugin in chat and Cowork can be reported under `chat`, `cowork`, or `chat_cowork_unified` instead. `cc_security_autopatch` is work that Claude Security runs for the organization. Some unattributed usage is reported as "other".

  - `rbac_group_id: string or null`

    RBAC group (team) the usage is attributed to, in the public tagged `rbac_group_...` spelling — the same spelling the activity resources use for this key, so the same team has one id across resources and it round-trips as an `rbac_group_ids[]` filter value. Populated only when `rbac_group_id` is in `group_by[]`. Any-membership semantics: a user in several groups contributes their full usage to each of those groups' rows, so the named-group rows overlap and their sum can exceed the org total. A null value is the single unassigned row: users in no group on that (UTC) day. For the true org total, run the same query without `group_by[]`.

  - `requests: number or null`

    Number of API requests in this row's scope. For sandbox / code-execution events, this counts execution spans rather than HTTP requests (these rows surface with `product: null`).

  - `server_tool_use: BetaAnalyticsServerToolUse`

    Server-side tool usage metrics.

    - `web_search_requests: number`

      The number of web search requests made.

  - `slack_channel_id: string or null`

    Slack channel the usage originated from. Populated only when `slack_channel_id` is in `group_by[]`; null for usage outside Slack, for some Claude Tag usage that has no channel recorded, and for usage recorded before channel attribution was enabled.

  - `speed: "fast" or "standard" or null`

    Inference speed mode of the usage or cost: `fast` or `standard`. Null unless `speed` is in `group_by[]`.

    - `"fast"`

    - `"standard"`

  - `starting_at: string or null`

    Start of the row's UTC time bucket (inclusive), as an RFC 3339 timestamp. Null unless `bucket_width` is set; without `bucket_width`, each row aggregates the requested range with `starting_at` and `ending_at` each rounded down to the hour.

    format: date-time

  - `total_tokens: number`

    Total token count across all token types. This is the value the default `order_by` (`total_tokens`) sorts on.

  - `uncached_input_tokens: number`

    The number of uncached input tokens processed.

- `data_refreshed_at: string or null`

  RFC 3339 timestamp of the export this response was served from. Null when no export yet covers any part of the requested range, in which case `data` is empty. Data beyond this watermark is incomplete; for stable results, set `ending_at` to this value or earlier. Data is typically refreshed every 4 hours. Values can be revised as late events arrive and reconciliation runs, until about 7 days after the end of the calendar month the usage falls in; for example, values for October 1 can change until about November 7.

  format: date-time

- `has_more: boolean`

  Whether another page is available. When true, pass `next_page` as the `page` parameter to fetch it.

- `next_page: string or null`

  Opaque cursor for the next page, or null when `has_more` is false. Pass it as the `page` parameter, keeping the other parameters unchanged. A cursor can expire after the underlying data refreshes; the request then returns HTTP 410 and pagination must restart from the first page.

- `organization_id: string`

  ID of the Organization.

## Example

```bash
curl -G https://api.anthropic.com/v1/organizations/analytics/user_usage_report \
    -H 'anthropic-version: 2026-10-21' \
    -H "Authorization: Bearer $ANTHROPIC_API_KEY" \
    -d 'starting_at=2026-09-01T00:00:00Z'
```

### Response (200)

```json
{
  "data": [
    {
      "actor": {
        "deleted": true,
        "email_address": "jane@example.com",
        "name": "Jane Smith",
        "type": "user_actor",
        "user_id": "user_01AbCdEfGhIjKlMnOpQrSt"
      },
      "cache_creation": {
        "ephemeral_1h_input_tokens": 0,
        "ephemeral_5m_input_tokens": 0
      },
      "cache_read_input_tokens": 3200000,
      "claude_tag_category": "dm",
      "claude_tag_user_id": "U0123ABCDEF",
      "context_window": "0-200k",
      "ending_at": "2019-12-27T18:11:19.117Z",
      "inference_geo": "global",
      "model": "claude-opus-5-5",
      "output_tokens": 891000,
      "product": "chat",
      "rbac_group_id": "rbac_group_012rppKaSVsmTo6NqRDXQXNF",
      "requests": 128,
      "server_tool_use": {
        "web_search_requests": 10
      },
      "slack_channel_id": "C0123ABCDEF",
      "speed": "fast",
      "starting_at": "2019-12-27T18:11:19.117Z",
      "total_tokens": 5377000,
      "uncached_input_tokens": 1284500
    }
  ],
  "data_refreshed_at": "2019-12-27T18:11:19.117Z",
  "has_more": true,
  "next_page": "next_page",
  "organization_id": "org_013FP9SaFPBg7Kw7fetjn6cF"
}
```