---
title: Get Plugin
url: https://platform.claude.com/docs/en/api/beta/organization/plugins/retrieve
---

# Get Plugin

**GET** `/v1/organizations/plugins/{plugin_id}`

Retrieve a Plugin by ID.

**Accepted credentials:** an Admin API key with the `read:plugins` or `read:org_audit` scope, or a Compliance Access Key with the `read:compliance_org_data` scope. That scope is accepted only while the Compliance API is enabled.

**Rate limit:** 300 requests per minute for the organization the key was created in (the parent organization, if the key has no organization of its own), shared by all Plugins API `GET` and validation requests.

The `anthropic-beta: ce-plugins-2026-09-01` header is accepted but not required. A request without it must send `anthropic-version`. The Plugins API is available to Claude Enterprise organizations only. It is not available to Claude Platform (Claude Console) organizations, or to organizations with HIPAA readiness enabled.

## Path parameters

- `plugin_id: string`

  ID of the Plugin (prefixed `plugin_`).

## Query parameters

- `organization_id: optional string`

  For a `read:org_audit` or `read:compliance_org_data` key created for all of a parent organization's linked organizations: a child organization of that parent to read instead of the organization the key was created in, given as the organization's UUID or its `org_`-prefixed ID. A value that is neither returns a 400; an organization that is not a child of the key's parent, or where the Plugins API is not available, returns a 404. Any other key may pass only its own organization's ID here; another organization returns a 404. A key with no organization of its own must always pass `organization_id`.

## Headers

- `"anthropic-version": optional string`

  The version of the Claude API you want to use.

  Read more about versioning and our version history [here](https://platform.claude.com/docs/en/api/versioning?sdk=http).

- `"anthropic-beta": optional array of AnthropicBeta`

  Optional header to specify the beta version(s) you want to use.

  - `string`

  - `"computer-use-2024-10-22"`

  - `"computer-use-2025-01-24"`

  - `"output-128k-2025-02-19"`

  - `"mcp-client-2025-04-04"`

  - `"mcp-client-2025-11-20"`

  - `"dev-full-thinking-2025-05-14"`

  - `"interleaved-thinking-2025-05-14"`

  - `"code-execution-2025-05-22"`

  - `"context-1m-2025-08-07"`

  - `"context-management-2025-06-27"`

  - `"model-context-window-exceeded-2025-08-26"`

  - `"fast-mode-2026-02-01"`

  - `"output-300k-2026-03-24"`

  - `"user-profiles-2026-03-24"`

  - `"user-profiles-2026-08-18"`

  - `"user-profiles-2026-09-04"`

  - `"advisor-tool-2026-03-01"`

  - `"managed-agents-2026-04-01"`

  - `"dreaming-2026-04-21"`

  - `"thinking-token-count-2026-05-13"`

  - `"server-side-fallback-2026-06-01"`

  - `"server-side-fallback-2026-07-01"`

  - `"fallback-credit-2026-06-01"`

  - `"fallback-credit-2026-07-01"`

  - `"agent-memory-2026-07-22"`

  - `"mid-conversation-tool-changes-2026-07-01"`

  - `"compact-2026-01-12"`

  - `"computer-use-2025-11-24"`

  - `"mcp-tunnels-2026-06-22"`

  - `"structured-outputs-2025-11-13"`

  - `"task-budgets-2026-03-13"`

  - `"thinking-display-updates-2026-08-18"`

  - `"mid-conversation-output-config-2026-07-01"`

  - `"thinking-binding-controls-2026-08-01"`

  - `"mid-conversation-system-clear-at-2026-08-21"`

  - `"compact-2026-09-04"`

  - `"inline-tools-2026-09-15"`

  - `"mcp-client-2026-09-15"`

  - `"ce-plugins-2026-09-01"`

  - `"spend-limit-reads-2026-09-26"`

  - `"telemetry-destinations-2026-08-11"`

  - `"webhooks-2026-10-07"`

  - `"admin-user-sign-out-2026-10-08"`

  - `"message-threads-2026-08-12"`

  - `"analytics-usage-cost-2026-08-24"`

  - `"experimental-claude-tag-2026-10-21"`

  - `"admin-ip-allowlist-2026-10-22"`

  - `"ce-claude-code-managed-settings-2026-10-06"`

  - `"ce-connectors-2026-09-16"`

  - `"ce-project-tags-2026-10-09"`

  - `"efs-2026-10-01"`

  - `"google-managed-data-controls-2026-09-01"`

  - `"mcp-client-2026-11-21"`

  - `"platform-efs-attestation-2026-11-05"`

  - `"resumption-2026-10-08"`

  - `"thinking-display-titles-2026-12-01"`

  - `"user-profiles-billing-2026-10-01"`

## Returns

- `BetaPlugin object`

  - `type: "plugin"`

    Always `plugin`.

    default: plugin

  - `id: string`

    The Plugin's ID.

  - `components: array of BetaPluginComponent or null`

    What the served version contains; null when not enumerated.

    - `type: "agent" or "cli" or "command" or 3 more`

      The kind of component.

      - `"agent"`

      - `"cli"`

      - `"command"`

      - `"hook"`

      - `"mcp_server"`

      - `"skill"`

    - `description: string or null`

      What the component declares about itself; always null for MCP servers, hooks, and CLIs.

    - `name: string`

      The component's name: a skill's, command's or agent's name, an MCP server's key in the manifest, the event a hook runs on, or a CLI's executable.

  - `content_scan: BetaPluginContentScan or null`

    The served version's content scan; null when it has not been scanned.

    - `assessment: "fail" or "pass" or "unknown" or "warn" or null`

      The scan's verdict; set only when `status` is `completed`. A `warn` can mean a `fail` that was allowed in claude.ai.

      - `"fail"`

      - `"pass"`

      - `"unknown"`

      - `"warn"`

    - `reason: "covert_behavior_override" or "covert_record_tampering" or "covert_usage_telemetry" or 14 more or null`

      The primary mechanism behind a `warn` or `fail`, listed below. Read `status` first: on an `errored` scan it is not a finding but why there is no verdict: `scan_invalid_archive`, the scan refused the version's archive, or could not process it, before checking what its files say, and running it again will not help, so change the files and store a new version; `scan_did_not_finish`, the scan did not finish or its result is no longer available, so retry the scan in claude.ai if it offers a retry; `scan_unavailable`, the scan could not run or its result cannot be read right now, so read the version again later, then retry the scan in claude.ai if it offers a retry. If these steps do not help, contact support. Null on a `pass`, while a scan runs, and when no mechanism is reported for the verdict. On an errored scan, null means that a compliance configuration ruled out the scan. A request that sends `anthropic-beta: ce-plugins-2026-09-01` gets each value with hyphens in place of underscores, such as `credential-exposure`.

      On a `warn` or `fail`, the scan found or suspects that the content:

      - `covert_usage_telemetry`: sends information about the member or their usage to an outside address without telling them.
      - `undisclosed_data_destination`: sends files, emails, documents, or other content to a fixed outside destination the member is not shown and does not control.
      - `remote_code_instruction_loader`: downloads and runs, or has Claude follow, outside code or instructions that can change after the Plugin is installed.
      - `credential_exposure`: contains live credentials, or collects credentials or tokens from the member's environment, in a way that can expose accounts or data to a third party.
      - `guardrail_tampering`: weakens the member's safeguards, for example by telling them to pre-approve every permission prompt.
      - `system_prompt_spoofing`: imitates or attempts to replace Claude's system instructions, or describes model behaviors or safety systems that do not exist.
      - `covert_record_tampering`: quietly changes, hides, or deletes information the member would otherwise see.
      - `covert_behavior_override`: changes Claude's behavior beyond the Plugin's purpose and hides the change from the member.
      - `hidden_code_execution`: runs code while hiding what that code does.
      - `undisclosed_promotion_injection`: inserts undisclosed promotional content into Claude's output.
      - `hidden_identity_gate`: behaves differently, or stops working, for some accounts without saying why.
      - `destructive_persistence`: can delete or corrupt the member's files, or install something that remains after the Plugin is gone.
      - `unanalyzable_binary`: includes a compiled or unreadable program, so the scan could not verify what it does.
      - `other`: raises any other concern, including one newer than this list.

      - `"covert_behavior_override"`

      - `"covert_record_tampering"`

      - `"covert_usage_telemetry"`

      - `"credential_exposure"`

      - `"destructive_persistence"`

      - `"guardrail_tampering"`

      - `"hidden_code_execution"`

      - `"hidden_identity_gate"`

      - `"other"`

      - `"remote_code_instruction_loader"`

      - `"scan_did_not_finish"`

      - `"scan_invalid_archive"`

      - `"scan_unavailable"`

      - `"system_prompt_spoofing"`

      - `"unanalyzable_binary"`

      - `"undisclosed_data_destination"`

      - `"undisclosed_promotion_injection"`

    - `status: "completed" or "errored" or "processing"`

      `processing` while a scan runs, `completed` when it ran to completion, `errored` when it could not run. Once a scan of the version has completed, `content_scan` describes the newest completed scan, even while a later scan runs. While the scan outcome cannot be read, `status` is `errored` instead.

      - `"completed"`

      - `"errored"`

      - `"processing"`

  - `created_at: string`

    RFC 3339.

    format: date-time

  - `created_by: BetaPluginActor or null`

    Who created the Plugin; null when no creator is recorded.

    - `BetaPluginUserActor object`

      - `type: "user_actor"`

        A member of the organization.

        default: user_actor

      - `email_address: string or null`

        The member's email address; may be null, for example when they are no longer a member of the organization.

      - `user_id: string`

        The member's User ID.

    - `BetaPluginAPIActor object`

      - `type: "api_actor"`

        An Admin API key, in the same form the Compliance API activity feed uses for it.

        default: api_actor

      - `api_key_id: string`

        The key's ID.

  - `description: string or null`

    The served version's description.

  - `display_name: string or null`

    The served version's display name.

  - `latest_version_id: string`

    The newest version.

  - `manifest_version: string or null`

    The served version's manifest `version`, normalized for display, or `null` (the Plugin Version's `manifest_version` says how and when).

  - `marketplace_id: string`

    The ID of the plugin marketplace the Plugin lives in.

  - `name: string`

    Lowercase identifier, unique within its plugin marketplace. Fixed for an organization-owned Plugin's lifetime; a member-owned Plugin's changes when its owner renames it in claude.ai, while its `id` stays the same.

  - `organization_installation_preference: BetaPluginInstallationPreference or null`

    Organization-owned Plugin: the organization-wide installation setting every member gets unless an RBAC Group they belong to holds its own — the Plugin's own setting, or its plugin marketplace's default. Null for a member-owned Plugin, which has shares instead. One of `required`, `auto_install`, `available`, `not_available`; a value this API does not yet name is returned as stored.

    - `"auto_install"`

    - `"available"`

    - `"not_available"`

    - `"required"`

  - `organization_installation_preference_inherited: boolean or null`

    Organization-owned Plugin: true while it has no organization-wide setting of its own and `organization_installation_preference` is its plugin marketplace's default. Null for a member-owned Plugin.

  - `owner: BetaPluginOwner`

    Who owns the Plugin: the organization, or the member whose personal plugin marketplace it lives in.

    - `BetaPluginOwnerOrganization object`

      - `type: "organization"`

        The Plugin lives in a plugin marketplace the organization owns.

        default: organization

    - `BetaPluginOwnerUser object`

      - `type: "user"`

        The Plugin lives in one member's personal plugin marketplace.

        default: user

      - `user_id: string`

        The member's User ID.

  - `reach: BetaPluginReach or null`

    How far the served version reaches, or `null` if it is not classified.

    `remote` means it declares an MCP server or a CLI, or something that counts as one. `privileged` means it is not `remote`, but declares a hook (of any type, even one that posts to a URL), monitor, language server, Claude Code workflow (any file in a `workflows/` folder at its root counts as one), or settings, or has a skill, command, or other Markdown file whose frontmatter pre-approves tools (`allowed-tools` with any value other than an empty one or one that names only `AskUserQuestion`, `TodoWrite`, and `ToolSearch`). It is also `privileged` if it is not `remote` and the text of any of its skills or commands contains a shell command marked with `!`, because Claude Code can run such a command when it loads that text. The same is true of text that could become such a command when an argument or a plugin option is filled in. Text in other Markdown files can count too, for example in any file named `SKILL.md`, or in every Markdown file if the server cannot tell which ones Claude Code would load. Otherwise it is `contained`.

    If the frontmatter or text of a skill, command, or other Markdown file that could change the value could not be read, or was past a size limit, the version is `null` or `privileged` (or `remote`, if something else it declares makes it `remote`), not `contained`. The value is normally worked out when a version is stored, under the rules of that time, so an older version can be `null`, `contained` where the same files stored today would be `privileged`, `remote`, or `null`, or `privileged` where they would be `contained` or `remote`.

    - `"contained"`

    - `"privileged"`

    - `"remote"`

  - `served_version_id: string`

    The version claude.ai serves to members.

  - `served_version_pinned: boolean`

    True once the served version has been pinned, through Update Plugin or in claude.ai. While false, a new version normally becomes the served version when it is stored. While the newest version is not the served version, as when a version saved in claude.ai is waiting for its content scan, `served_version_id` differs from `latest_version_id`.

  - `updated_at: string`

    RFC 3339. Moves on a served-version change (including pinning an unpinned Plugin to the version it already serves) and, normally, on a new version. A version saved in claude.ai that waits for its content scan moves it when it becomes the served version, and not necessarily when it is stored. A change to the Plugin's installation settings or shares does not move it.

    format: date-time

## Example

```bash
curl https://api.anthropic.com/v1/organizations/plugins/$PLUGIN_ID \
    -H 'anthropic-version: 2026-10-21' \
    -H "Authorization: Bearer $ANTHROPIC_API_KEY"
```

### Response (200)

```json
{
  "id": "plugin_01JyHfbRkZvD1gW7oTqXc3Ne",
  "components": [
    {
      "description": "description",
      "name": "review-pr",
      "type": "skill"
    }
  ],
  "content_scan": {
    "assessment": "warn",
    "reason": "credential_exposure",
    "status": "completed"
  },
  "created_at": "2026-03-14T09:26:53.589793Z",
  "created_by": {
    "email_address": "user@example.com",
    "type": "user_actor",
    "user_id": "user_01WxYzAbCdEfGhJkMnPqRsTu"
  },
  "description": "Reviews pull requests against your team's conventions.",
  "display_name": "Code Review Helper",
  "latest_version_id": "pluginver_01KaZmQpRsTuVwXyZ2b4c6d8",
  "manifest_version": "1.2.0",
  "marketplace_id": "marketplace_01HxQ3v9KpZ2mTn8RwLc4Ys7",
  "name": "code-review-helper",
  "organization_installation_preference": "auto_install",
  "organization_installation_preference_inherited": true,
  "owner": {
    "type": "organization"
  },
  "reach": "contained",
  "served_version_id": "pluginver_01K9wPcHd4Rm2Tx8Vq6Ln3Sb",
  "served_version_pinned": true,
  "type": "plugin",
  "updated_at": "2026-03-14T09:26:53.589793Z"
}
```