---
title: Get Plugin Marketplace
url: https://platform.claude.com/docs/en/api/beta/organization/plugin_marketplaces/retrieve
---

# Get Plugin Marketplace

**GET** `/v1/organizations/plugin_marketplaces/{marketplace_id}`

Retrieve a plugin marketplace by ID.

**Accepted credentials:** an Admin API key with the `read:plugins` or `read:org_audit` scope, or a Compliance Access Key with the `read:compliance_org_data` scope. That scope is accepted only while the Compliance API is enabled.

**Rate limit:** 300 requests per minute for the organization the key was created in (the parent organization, if the key has no organization of its own), shared by all Plugins API `GET` and validation requests.

The `anthropic-beta: ce-plugins-2026-09-01` header is accepted but not required. A request without it must send `anthropic-version`. The Plugins API is available to Claude Enterprise organizations only. It is not available to Claude Platform (Claude Console) organizations, or to organizations with HIPAA readiness enabled.

## Path parameters

- `marketplace_id: string`

  ID of the plugin marketplace (prefixed `marketplace_`).

## Query parameters

- `organization_id: optional string`

  For a `read:org_audit` or `read:compliance_org_data` key created for all of a parent organization's linked organizations: a child organization of that parent to read instead of the organization the key was created in, given as the organization's UUID or its `org_`-prefixed ID. A value that is neither returns a 400; an organization that is not a child of the key's parent, or where the Plugins API is not available, returns a 404. Any other key may pass only its own organization's ID here; another organization returns a 404. A key with no organization of its own must always pass `organization_id`.

## Headers

- `"anthropic-version": optional string`

  The version of the Claude API you want to use.

  Read more about versioning and our version history [here](https://platform.claude.com/docs/en/api/versioning?sdk=http).

- `"anthropic-beta": optional array of AnthropicBeta`

  Optional header to specify the beta version(s) you want to use.

  - `string`

  - `"computer-use-2024-10-22"`

  - `"computer-use-2025-01-24"`

  - `"output-128k-2025-02-19"`

  - `"mcp-client-2025-04-04"`

  - `"mcp-client-2025-11-20"`

  - `"dev-full-thinking-2025-05-14"`

  - `"interleaved-thinking-2025-05-14"`

  - `"code-execution-2025-05-22"`

  - `"context-1m-2025-08-07"`

  - `"context-management-2025-06-27"`

  - `"model-context-window-exceeded-2025-08-26"`

  - `"fast-mode-2026-02-01"`

  - `"output-300k-2026-03-24"`

  - `"user-profiles-2026-03-24"`

  - `"user-profiles-2026-08-18"`

  - `"user-profiles-2026-09-04"`

  - `"advisor-tool-2026-03-01"`

  - `"managed-agents-2026-04-01"`

  - `"dreaming-2026-04-21"`

  - `"thinking-token-count-2026-05-13"`

  - `"server-side-fallback-2026-06-01"`

  - `"server-side-fallback-2026-07-01"`

  - `"fallback-credit-2026-06-01"`

  - `"fallback-credit-2026-07-01"`

  - `"agent-memory-2026-07-22"`

  - `"mid-conversation-tool-changes-2026-07-01"`

  - `"compact-2026-01-12"`

  - `"computer-use-2025-11-24"`

  - `"mcp-tunnels-2026-06-22"`

  - `"structured-outputs-2025-11-13"`

  - `"task-budgets-2026-03-13"`

  - `"thinking-display-updates-2026-08-18"`

  - `"mid-conversation-output-config-2026-07-01"`

  - `"thinking-binding-controls-2026-08-01"`

  - `"mid-conversation-system-clear-at-2026-08-21"`

  - `"compact-2026-09-04"`

  - `"inline-tools-2026-09-15"`

  - `"mcp-client-2026-09-15"`

  - `"ce-plugins-2026-09-01"`

  - `"spend-limit-reads-2026-09-26"`

  - `"telemetry-destinations-2026-08-11"`

  - `"webhooks-2026-10-07"`

  - `"admin-user-sign-out-2026-10-08"`

  - `"message-threads-2026-08-12"`

  - `"analytics-usage-cost-2026-08-24"`

  - `"experimental-claude-tag-2026-10-21"`

  - `"admin-ip-allowlist-2026-10-22"`

  - `"ce-claude-code-managed-settings-2026-10-06"`

  - `"ce-connectors-2026-09-16"`

  - `"ce-project-tags-2026-10-09"`

  - `"efs-2026-10-01"`

  - `"google-managed-data-controls-2026-09-01"`

  - `"mcp-client-2026-11-21"`

  - `"platform-efs-attestation-2026-11-05"`

  - `"resumption-2026-10-08"`

  - `"thinking-display-titles-2026-12-01"`

  - `"user-profiles-billing-2026-10-01"`

## Returns

- `BetaPluginMarketplace object`

  - `type: "plugin_marketplace"`

    Always `plugin_marketplace`.

    default: plugin_marketplace

  - `id: string`

    The plugin marketplace's ID, prefixed `marketplace_`.

  - `created_at: string`

    RFC 3339.

    format: date-time

  - `default_installation_preference: BetaPluginInstallationPreference or null`

    Organization plugin marketplace: the organization-wide setting every Plugin in it with no setting of its own gets. Null for a member's personal plugin marketplace. One of `required`, `auto_install`, `available`, `not_available`; a value this API does not yet name is returned as stored.

    - `"auto_install"`

    - `"available"`

    - `"not_available"`

    - `"required"`

  - `last_sync_ended_at: string or null`

    RFC 3339. When the most recent synchronization attempt to finish did so, whatever its outcome; for a repository plugin marketplace no synchronization has run on yet, when it was created. Null for a plugin marketplace that is not synchronized from a repository.

    format: date-time

  - `last_sync_read_sha: string or null`

    The commit the last synchronization attempt that reached the repository read, whether or not its content was then accepted (see `sync_status`); an attempt that ends `failed_auth` or `failed_transient` leaves it unchanged. Null until an attempt has first read the repository, and for a plugin marketplace that is not synchronized from a repository.

  - `name: string`

    Fixed for the plugin marketplace's lifetime.

  - `owner: BetaPluginOwner`

    The organization, or the member whose personal plugin marketplace it is.

    - `BetaPluginOwnerOrganization object`

      - `type: "organization"`

        The Plugin lives in a plugin marketplace the organization owns.

        default: organization

    - `BetaPluginOwnerUser object`

      - `type: "user"`

        The Plugin lives in one member's personal plugin marketplace.

        default: user

      - `user_id: string`

        The member's User ID.

  - `source: BetaPluginMarketplaceSource`

    Where the plugin marketplace's Plugins come from: `manual` when they are uploaded; `github`, `gitlab` or `public_git` when they are synchronized from the Git repository the owner connected, into which nothing can be uploaded; `directory` is Anthropic's own catalog, which this API does not list. A value this API does not yet name is returned as stored.

    - `"directory"`

    - `"github"`

    - `"gitlab"`

    - `"manual"`

    - `"public_git"`

  - `sync_status: "failed_auth" or "failed_content" or "failed_limits" or 3 more or null`

    Outcome of the plugin marketplace's most recent synchronization: one of `success`, `in_progress`, `failed_content`, `failed_transient`, `failed_auth`, `failed_limits`; a value this API does not yet name is returned as stored. Null until a synchronization is first attempted — so always for a `manual` plugin marketplace.

    - `"failed_auth"`

    - `"failed_content"`

    - `"failed_limits"`

    - `"failed_transient"`

    - `"in_progress"`

    - `"success"`

## Example

```bash
curl https://api.anthropic.com/v1/organizations/plugin_marketplaces/$MARKETPLACE_ID \
    -H 'anthropic-version: 2026-10-21' \
    -H "Authorization: Bearer $ANTHROPIC_API_KEY"
```

### Response (200)

```json
{
  "id": "marketplace_01HxQ3v9KpZ2mTn8RwLc4Ys7",
  "created_at": "2026-03-14T09:26:53.589793Z",
  "default_installation_preference": "auto_install",
  "last_sync_ended_at": "2026-03-14T09:26:53.589793Z",
  "last_sync_read_sha": "9fceb02d0ae598e95dc970b74767f19372d61af8",
  "name": "engineering-tools",
  "owner": {
    "type": "organization"
  },
  "source": "directory",
  "sync_status": "success",
  "type": "plugin_marketplace"
}
```