---
title: Get Plugin Usage
url: https://platform.claude.com/docs/en/api/beta/organization/analytics/plugins/list
---

# Get Plugin Usage

**GET** `/v1/organizations/analytics/plugins`

Get per-plugin install + invocation usage for a given day, with pagination.

Returns plugin usage metrics for the organization across Claude Code,
Cowork, and Chat and Cowork unified (Cowork's features inside claude.ai
chat), sorted by plugin name. The `plugin_name` value `third-party` is an
aggregate bucket, not a plugin: it collects plugin activity, from any
surface, for which the reporting client did not provide a plugin name — so
an organization's own plugins can contribute both to their own named rows
and to this bucket.

The `plugin_name` value `anthropic-skills` is usually not a plugin that
members installed. It collects use of skills that the Claude desktop app
adds to some of the Cowork and Claude Code sessions it runs, such as
Anthropic's built-in skills and skills enabled on a member's account.
Skills used in chat or in cloud sessions almost never add to this row. So
it can fall even when skill use does not, for example when work moves to
chat or cloud sessions after Chat and Cowork unified is turned on.

Skill use recorded without any plugin is in no `/plugins` row.
`third-party` does not collect it, because that row is for plugins whose
name was not provided. Outside those desktop sessions, this can include
skills enabled on a member's account. Use `/skills` to track skill use.

Use `group_by[]` to break usage out per member, per RBAC group, or per
product surface, and `filter[]` to scope results; the parameter
descriptions list the supported dimensions. Requires an API key with the
`read:analytics` scope. `starting_date` / `ending_date` select
range-rollup mode like `/skills`.

## Query parameters

- `date: optional string`

  UTC date in YYYY-MM-DD format. The day to get plugin usage for. Data is typically available with a 1-day lag (varies by query; the error for a too-recent date names the latest available day) and may be revised by a few percent over the following days. No earlier than 2026-01-01.

  format: date

- `ending_date: optional string`

  UTC date in YYYY-MM-DD format. End of the date range (exclusive); only valid with `starting_date`. Data is typically available with a 1-day lag (varies by query; the error for a too-recent date names the latest available day), so this can be at most today — which is also the default when omitted, resolved once when the first page is served and reused for the rest of the pagination sequence. At most 366 days after `starting_date`.

  format: date

- `"filter[]": optional array of string`

  Filters as `dimension:value`, e.g. `filter[]=rbac_group_id:{id}`. Repeat the param for OR within a dimension and across dimensions for AND. Supported dimensions on this endpoint: `plugin_name`, `product`, `rbac_group_id`, `user_id`. Value forms: `plugin_name` matches case-insensitively; `product` is `chat_cowork_unified`, `claude_code`, or `cowork` (the only surfaces with plugin attribution); `rbac_group_id` takes the tagged id (`rbac_group_...`, as emitted in responses and by the spend-limits API) or a bare group UUID, and matches users who held the group at any point during each covered UTC day (time-of-usage attribution); `user_id` takes a tagged user id (`user_...`), as emitted in responses. An unsupported dimension returns 400. At most 100 entries. `chat_cowork_unified` is accepted as a `product` value only where Chat and Cowork unified is available.

  maxItems: 100

- `"group_by[]": optional array of BetaAnalyticsPluginGroupBy`

  Dimensions to break results out by (e.g. `group_by[]=user_id`). Supported on this endpoint: `product`, `rbac_group_id`, `user_id`. On this endpoint `product` takes the values `chat_cowork_unified`, `claude_code`, or `cowork` only (the surfaces with plugin attribution). Grouped rows carry the requested dimension values as additional fields and paginate like ungrouped responses via `next_page`; an unsupported dimension returns 400. `rbac_group_id` attributes a user to every group they held at any point during each covered UTC day, so grouped rows are not an exclusive partition and can sum above org-level totals. At most 100 entries.

  maxItems: 100

  - `"product"`

  - `"rbac_group_id"`

  - `"user_id"`

- `limit: optional number`

  Number of results per page (1-1000, default 100).

  minimum: 1, maximum: 1000

- `order: optional BetaAnalyticsOrder`

  Sort direction: `asc` or `desc`. Defaults to `asc` for the endpoint's sort column and to `desc` when `order_by` names a metric (a top-N ranking). Applies to `order_by`, or to the endpoint's default sort field when `order_by` is omitted.

  - `"asc"`

  - `"desc"`

- `order_by: optional string`

  Sort field. Supported on this endpoint: `plugin_name`, `distinct_user_count`, `install_count`, `invocation_count`. An unsupported value returns 400. The default is `plugin_name`. Sending it, or `order` without `order_by`, returns 400 if the request also has `group_by[]` or a filter on `product`, `rbac_group_id`, or `user_id`.

- `page: optional string`

  Opaque cursor from a previous response's `next_page` field.

- `starting_date: optional string`

  UTC date in YYYY-MM-DD format. Start of a date range (inclusive). Enables rollup mode: one row per entity aggregated over the whole range — addable counters are summed across days, and a distinct count is never summed where summing could double-count (a field's range value is recomputed exactly over the window, approximate with typical error under 2%, null, or — for the creation-event counts, whose per-day values cannot overlap — a per-day sum that is itself exact; each field's own description says which). Use either `date` or `starting_date`, not both. Data is typically available with a 1-day lag (varies by query; the error for a too-recent date names the latest available day) and may be revised by a few percent over the following days. No earlier than 2026-01-01.

  format: date

## Headers

- `"anthropic-version": optional string`

  The version of the Claude API you want to use.

  Read more about versioning and our version history [here](https://platform.claude.com/docs/en/api/versioning?sdk=http).

## Returns

- `data: array of BetaAnalyticsPluginActivity`

  - `claude_code_metrics: BetaAnalyticsPluginClaudeCodeMetrics`

    Claude Code activity metrics for a single plugin on a given day.

    - `distinct_session_plugin_used_count: number or null`

      Number of distinct Claude Code sessions in which the plugin was invoked. Null on aggregated rows where a distinct count cannot be computed.

  - `cowork_metrics: BetaAnalyticsPluginCoworkMetrics`

    Cowork activity metrics for a single plugin on a given day.

    - `distinct_session_plugin_used_count: number or null`

      Number of distinct Cowork sessions in which the plugin was invoked. Null on aggregated rows where a distinct count cannot be computed.

  - `distinct_user_count: number`

    Number of distinct users with recorded install or invocation activity for the plugin on the requested day (install-only users count), or, in date-range mode, over the requested window — recomputed as an exact distinct count over the window, never a sum of per-day values.

  - `install_count: number or null`

    Number of distinct users who installed the plugin on the requested day, or, in date-range mode, over the requested window — recomputed as an exact distinct count over the window, never a sum of per-day values.

  - `invocation_count: number`

    Number of plugin invocations on the requested day

  - `organization_plugin_id: string or null`

    ID of the organization's own plugin that matches this row, or null if there's no match or the ID is unknown. The Plugins API uses the same ID. Usage reported for this ID may include other plugins with the same name. A future API version will move this ID to `plugin_id`.

  - `plugin_id: string or null`

    Same as `qualified_plugin_name`. A future API version will return the plugin's ID here instead.

  - `plugin_name: string`

    Name of the plugin

  - `qualified_plugin_name: string or null`

    Plugin and marketplace name (e.g. `serena@claude-plugins-official`). Null if it isn't known.

  - `chat_cowork_unified_metrics: optional BetaAnalyticsPluginChatCoworkUnifiedMetrics or null`

    Plugin use recorded while members had Chat and Cowork unified (Cowork's features inside claude.ai chat) turned on. A count is null in date-range mode where it cannot be computed. Omitted from the response where Chat and Cowork unified is not available.

    - `distinct_session_plugin_used_count: number or null`

      Same measure as `cowork_metrics.distinct_session_plugin_used_count`, for activity recorded while members had Chat and Cowork unified turned on. Null on aggregated rows where a distinct count cannot be computed.

  - `product: optional string or null`

    Product that produced this row's activity: one of `chat`, `claude_code`, `cowork`, `office_agent`, or `chat_cowork_unified` (Chat and Cowork unified). These are the canonical Cost & Usage product names; an `office_agent` row's per-surface breakdown is in its `office_metrics`. On `/plugins` only `cowork`, `claude_code` and `chat_cowork_unified` occur (the only surfaces with plugin attribution); on `/artifacts` only `chat`, `claude_code`, `cowork` and `chat_cowork_unified` occur (the surfaces that create artifacts); `/apps/chat/projects` does not support the product dimension (a `product` entry in `group_by[]` or `filter[]` there is rejected). Present only when the request grouped by `product`.

  - `rbac_group_id: optional string or null`

    Tagged RBAC group identifier (`rbac_group_...`), matching the spend-limits API spelling. Present only when the request grouped by `rbac_group_id`.

  - `rbac_group_name: optional string or null`

    Resolved RBAC group display name, alongside `rbac_group_id` when name resolution is available. Null if the group has been deleted or its name could not be resolved; `rbac_group_id` remains the stable key.

  - `user_id: optional string or null`

    Tagged user identifier (e.g. `user_...`). Present only when the request grouped by `user_id`.

- `next_page: string or null`

  Opaque cursor for the next page, or null if no more results

## Example

```bash
curl https://api.anthropic.com/v1/organizations/analytics/plugins \
    -H 'anthropic-version: 2026-10-21' \
    -H "Authorization: Bearer $ANTHROPIC_API_KEY"
```

### Response (200)

```json
{
  "data": [
    {
      "claude_code_metrics": {
        "distinct_session_plugin_used_count": 0
      },
      "cowork_metrics": {
        "distinct_session_plugin_used_count": 0
      },
      "distinct_user_count": 0,
      "install_count": 0,
      "invocation_count": 0,
      "organization_plugin_id": "organization_plugin_id",
      "plugin_id": "plugin_id",
      "plugin_name": "plugin_name",
      "qualified_plugin_name": "qualified_plugin_name",
      "chat_cowork_unified_metrics": {
        "distinct_session_plugin_used_count": 0
      },
      "product": "product",
      "rbac_group_id": "rbac_group_id",
      "rbac_group_name": "rbac_group_name",
      "user_id": "user_id"
    }
  ],
  "next_page": "next_page"
}
```