---
title: Get Plugin Version
url: https://platform.claude.com/docs/en/api/beta/organization/plugins/versions/retrieve
---

# Get Plugin Version

**GET** `/v1/organizations/plugins/{plugin_id}/versions/{version}`

Retrieve one version of a Plugin by its ID, or the Plugin's newest version.

**Accepted credentials:** an Admin API key with the `read:plugins` or `read:org_audit` scope, or a Compliance Access Key with the `read:compliance_org_data` scope. That scope is accepted only while the Compliance API is enabled.

**Rate limit:** 300 requests per minute for the organization the key was created in (the parent organization, if the key has no organization of its own), shared by all Plugins API `GET` and validation requests.

The `anthropic-beta: ce-plugins-2026-09-01` header is accepted but not required. A request without it must send `anthropic-version`. The Plugins API is available to Claude Enterprise organizations only. It is not available to Claude Platform (Claude Console) organizations, or to organizations with HIPAA readiness enabled.

## Path parameters

- `plugin_id: string`

  ID of the Plugin (prefixed `plugin_`).

- `version: string`

  ID of the Plugin Version (prefixed `pluginver_`), or `latest` for the newest one.

## Query parameters

- `organization_id: optional string`

  For a `read:org_audit` or `read:compliance_org_data` key created for all of a parent organization's linked organizations: a child organization of that parent to read instead of the organization the key was created in, given as the organization's UUID or its `org_`-prefixed ID. A value that is neither returns a 400; an organization that is not a child of the key's parent, or where the Plugins API is not available, returns a 404. Any other key may pass only its own organization's ID here; another organization returns a 404. A key with no organization of its own must always pass `organization_id`.

## Headers

- `"anthropic-version": optional string`

  The version of the Claude API you want to use.

  Read more about versioning and our version history [here](https://platform.claude.com/docs/en/api/versioning?sdk=http).

- `"anthropic-beta": optional array of AnthropicBeta`

  Optional header to specify the beta version(s) you want to use.

  - `string`

  - `"computer-use-2024-10-22"`

  - `"computer-use-2025-01-24"`

  - `"output-128k-2025-02-19"`

  - `"mcp-client-2025-04-04"`

  - `"mcp-client-2025-11-20"`

  - `"dev-full-thinking-2025-05-14"`

  - `"interleaved-thinking-2025-05-14"`

  - `"code-execution-2025-05-22"`

  - `"context-1m-2025-08-07"`

  - `"context-management-2025-06-27"`

  - `"model-context-window-exceeded-2025-08-26"`

  - `"fast-mode-2026-02-01"`

  - `"output-300k-2026-03-24"`

  - `"user-profiles-2026-03-24"`

  - `"user-profiles-2026-08-18"`

  - `"user-profiles-2026-09-04"`

  - `"advisor-tool-2026-03-01"`

  - `"managed-agents-2026-04-01"`

  - `"dreaming-2026-04-21"`

  - `"thinking-token-count-2026-05-13"`

  - `"server-side-fallback-2026-06-01"`

  - `"server-side-fallback-2026-07-01"`

  - `"fallback-credit-2026-06-01"`

  - `"fallback-credit-2026-07-01"`

  - `"agent-memory-2026-07-22"`

  - `"mid-conversation-tool-changes-2026-07-01"`

  - `"compact-2026-01-12"`

  - `"computer-use-2025-11-24"`

  - `"mcp-tunnels-2026-06-22"`

  - `"structured-outputs-2025-11-13"`

  - `"task-budgets-2026-03-13"`

  - `"thinking-display-updates-2026-08-18"`

  - `"mid-conversation-output-config-2026-07-01"`

  - `"thinking-binding-controls-2026-08-01"`

  - `"mid-conversation-system-clear-at-2026-08-21"`

  - `"compact-2026-09-04"`

  - `"inline-tools-2026-09-15"`

  - `"mcp-client-2026-09-15"`

  - `"ce-plugins-2026-09-01"`

  - `"spend-limit-reads-2026-09-26"`

  - `"telemetry-destinations-2026-08-11"`

  - `"webhooks-2026-10-07"`

  - `"admin-user-sign-out-2026-10-08"`

  - `"message-threads-2026-08-12"`

  - `"analytics-usage-cost-2026-08-24"`

  - `"experimental-claude-tag-2026-10-21"`

  - `"admin-ip-allowlist-2026-10-22"`

  - `"ce-claude-code-managed-settings-2026-10-06"`

  - `"ce-connectors-2026-09-16"`

  - `"ce-project-tags-2026-10-09"`

  - `"efs-2026-10-01"`

  - `"google-managed-data-controls-2026-09-01"`

  - `"mcp-client-2026-11-21"`

  - `"platform-efs-attestation-2026-11-05"`

  - `"resumption-2026-10-08"`

  - `"thinking-display-titles-2026-12-01"`

  - `"user-profiles-billing-2026-10-01"`

## Returns

- `BetaPluginVersion object`

  - `type: "plugin_version"`

    Always `plugin_version`.

    default: plugin_version

  - `id: string`

    The version's ID.

  - `components: array of BetaPluginComponent or null`

    What the version contains; null when not enumerated.

    - `type: "agent" or "cli" or "command" or 3 more`

      The kind of component.

      - `"agent"`

      - `"cli"`

      - `"command"`

      - `"hook"`

      - `"mcp_server"`

      - `"skill"`

    - `description: string or null`

      What the component declares about itself; always null for MCP servers, hooks, and CLIs.

    - `name: string`

      The component's name: a skill's, command's or agent's name, an MCP server's key in the manifest, the event a hook runs on, or a CLI's executable.

  - `content_scan: BetaPluginContentScan or null`

    This version's content scan; null when it has not been scanned.

    - `assessment: "fail" or "pass" or "unknown" or "warn" or null`

      The scan's verdict; set only when `status` is `completed`. A `warn` can mean a `fail` that was allowed in claude.ai.

      - `"fail"`

      - `"pass"`

      - `"unknown"`

      - `"warn"`

    - `reason: "covert_behavior_override" or "covert_record_tampering" or "covert_usage_telemetry" or 14 more or null`

      The primary mechanism behind a `warn` or `fail`, listed below. Read `status` first: on an `errored` scan it is not a finding but why there is no verdict: `scan_invalid_archive`, the scan refused the version's archive, or could not process it, before checking what its files say, and running it again will not help, so change the files and store a new version; `scan_did_not_finish`, the scan did not finish or its result is no longer available, so retry the scan in claude.ai if it offers a retry; `scan_unavailable`, the scan could not run or its result cannot be read right now, so read the version again later, then retry the scan in claude.ai if it offers a retry. If these steps do not help, contact support. Null on a `pass`, while a scan runs, and when no mechanism is reported for the verdict. On an errored scan, null means that a compliance configuration ruled out the scan. A request that sends `anthropic-beta: ce-plugins-2026-09-01` gets each value with hyphens in place of underscores, such as `credential-exposure`.

      On a `warn` or `fail`, the scan found or suspects that the content:

      - `covert_usage_telemetry`: sends information about the member or their usage to an outside address without telling them.
      - `undisclosed_data_destination`: sends files, emails, documents, or other content to a fixed outside destination the member is not shown and does not control.
      - `remote_code_instruction_loader`: downloads and runs, or has Claude follow, outside code or instructions that can change after the Plugin is installed.
      - `credential_exposure`: contains live credentials, or collects credentials or tokens from the member's environment, in a way that can expose accounts or data to a third party.
      - `guardrail_tampering`: weakens the member's safeguards, for example by telling them to pre-approve every permission prompt.
      - `system_prompt_spoofing`: imitates or attempts to replace Claude's system instructions, or describes model behaviors or safety systems that do not exist.
      - `covert_record_tampering`: quietly changes, hides, or deletes information the member would otherwise see.
      - `covert_behavior_override`: changes Claude's behavior beyond the Plugin's purpose and hides the change from the member.
      - `hidden_code_execution`: runs code while hiding what that code does.
      - `undisclosed_promotion_injection`: inserts undisclosed promotional content into Claude's output.
      - `hidden_identity_gate`: behaves differently, or stops working, for some accounts without saying why.
      - `destructive_persistence`: can delete or corrupt the member's files, or install something that remains after the Plugin is gone.
      - `unanalyzable_binary`: includes a compiled or unreadable program, so the scan could not verify what it does.
      - `other`: raises any other concern, including one newer than this list.

      - `"covert_behavior_override"`

      - `"covert_record_tampering"`

      - `"covert_usage_telemetry"`

      - `"credential_exposure"`

      - `"destructive_persistence"`

      - `"guardrail_tampering"`

      - `"hidden_code_execution"`

      - `"hidden_identity_gate"`

      - `"other"`

      - `"remote_code_instruction_loader"`

      - `"scan_did_not_finish"`

      - `"scan_invalid_archive"`

      - `"scan_unavailable"`

      - `"system_prompt_spoofing"`

      - `"unanalyzable_binary"`

      - `"undisclosed_data_destination"`

      - `"undisclosed_promotion_injection"`

    - `status: "completed" or "errored" or "processing"`

      `processing` while a scan runs, `completed` when it ran to completion, `errored` when it could not run. Once a scan of the version has completed, `content_scan` describes the newest completed scan, even while a later scan runs. While the scan outcome cannot be read, `status` is `errored` instead.

      - `"completed"`

      - `"errored"`

      - `"processing"`

  - `created_at: string`

    RFC 3339.

    format: date-time

  - `created_by: BetaPluginActor or null`

    Who uploaded this version; null when not recorded.

    - `BetaPluginUserActor object`

      - `type: "user_actor"`

        A member of the organization.

        default: user_actor

      - `email_address: string or null`

        The member's email address; may be null, for example when they are no longer a member of the organization.

      - `user_id: string`

        The member's User ID.

    - `BetaPluginAPIActor object`

      - `type: "api_actor"`

        An Admin API key, in the same form the Compliance API activity feed uses for it.

        default: api_actor

      - `api_key_id: string`

        The key's ID.

  - `description: string or null`

    The manifest's description; null when it declares none. The value can be longer than 500 characters, the limit on `description` in an uploaded manifest. A description that the manifest takes from a `SKILL.md` is cut to its first 500 characters. So if the manifest's description is the first 500 characters of exactly one distinct skill `description` in `components`, that skill `description` is returned instead.

  - `display_name: string or null`

    The manifest's display name; null when it declares none.

  - `manifest_version: string or null`

    The manifest's `version`, normalized for display: one leading `v` or `V` is dropped, and the result is returned only if it is 1 to 64 characters, starts with a digit, and uses only ASCII letters, digits, `.`, `+`, and `-`; otherwise `null`. For example, `"v1.4.0"` is returned as `"1.4.0"`, and `"latest"` as `null`. For a synchronized plugin, the `version` of its `marketplace.json` entry can take the place of the manifest's `version`. It is also `null` for a version stored before claude.ai began recording this field (August 2026).

  - `plugin_id: string`

    The Plugin's ID.

  - `reach: BetaPluginReach or null`

    How far the version reaches: `remote`, `privileged`, `contained`, or `null`, as defined on the Plugin's `reach`.

    - `"contained"`

    - `"privileged"`

    - `"remote"`

  - `release_notes: string or null`

    As supplied with the upload; null when none were supplied.

## Example

```bash
curl https://api.anthropic.com/v1/organizations/plugins/$PLUGIN_ID/versions/$VERSION \
    -H 'anthropic-version: 2026-10-21' \
    -H "Authorization: Bearer $ANTHROPIC_API_KEY"
```

### Response (200)

```json
{
  "id": "pluginver_01KaZmQpRsTuVwXyZ2b4c6d8",
  "components": [
    {
      "description": "description",
      "name": "review-pr",
      "type": "skill"
    }
  ],
  "content_scan": {
    "assessment": "warn",
    "reason": "credential_exposure",
    "status": "completed"
  },
  "created_at": "2026-03-14T09:26:53.589793Z",
  "created_by": {
    "email_address": "user@example.com",
    "type": "user_actor",
    "user_id": "user_01WxYzAbCdEfGhJkMnPqRsTu"
  },
  "description": "Reviews pull requests against your team's conventions.",
  "display_name": "Code Review Helper",
  "manifest_version": "1.2.0",
  "plugin_id": "plugin_01JyHfbRkZvD1gW7oTqXc3Ne",
  "reach": "contained",
  "release_notes": "Adds a review checklist for database migrations.",
  "type": "plugin_version"
}
```