---
title: Get Project Tag Key
url: https://platform.claude.com/docs/en/api/beta/organization/apps/project_tag_keys/retrieve
---

# Get Project Tag Key

**GET** `/v1/organizations/apps/project_tag_keys/{project_tag_key_id}`

Retrieve a tag key, archived or not.

**Accepted credentials:** an organization-level Admin API key with the `read:project_tags` scope.

Every request must include the beta header `anthropic-beta: ce-project-tags-2026-10-09`. The SDKs and the `ant` CLI send it for you. A request without it, or from an organization that doesn't have access to project tags, returns `404`. The Admin API for project tags is in beta for eligible Claude Enterprise organizations. See [Before you begin](https://platform.claude.com/docs/en/manage-claude/project-tags?sdk=http#before-you-begin).

## Path parameters

- `project_tag_key_id: string`

  ID of the tag key (prefixed `tkey_`).

## Headers

- `"anthropic-version": optional string`

  The version of the Claude API you want to use.

  Read more about versioning and our version history [here](https://platform.claude.com/docs/en/api/versioning?sdk=http).

- `"anthropic-beta": array of AnthropicBeta`

  This endpoint is in beta: requests must send `ce-project-tags-2026-10-09` in this header.

  - `string`

  - `"computer-use-2024-10-22"`

  - `"computer-use-2025-01-24"`

  - `"output-128k-2025-02-19"`

  - `"mcp-client-2025-04-04"`

  - `"mcp-client-2025-11-20"`

  - `"dev-full-thinking-2025-05-14"`

  - `"interleaved-thinking-2025-05-14"`

  - `"code-execution-2025-05-22"`

  - `"context-1m-2025-08-07"`

  - `"context-management-2025-06-27"`

  - `"model-context-window-exceeded-2025-08-26"`

  - `"fast-mode-2026-02-01"`

  - `"output-300k-2026-03-24"`

  - `"user-profiles-2026-03-24"`

  - `"user-profiles-2026-08-18"`

  - `"user-profiles-2026-09-04"`

  - `"advisor-tool-2026-03-01"`

  - `"managed-agents-2026-04-01"`

  - `"dreaming-2026-04-21"`

  - `"thinking-token-count-2026-05-13"`

  - `"server-side-fallback-2026-06-01"`

  - `"server-side-fallback-2026-07-01"`

  - `"fallback-credit-2026-06-01"`

  - `"fallback-credit-2026-07-01"`

  - `"agent-memory-2026-07-22"`

  - `"mid-conversation-tool-changes-2026-07-01"`

  - `"compact-2026-01-12"`

  - `"computer-use-2025-11-24"`

  - `"mcp-tunnels-2026-06-22"`

  - `"structured-outputs-2025-11-13"`

  - `"task-budgets-2026-03-13"`

  - `"thinking-display-updates-2026-08-18"`

  - `"mid-conversation-output-config-2026-07-01"`

  - `"thinking-binding-controls-2026-08-01"`

  - `"mid-conversation-system-clear-at-2026-08-21"`

  - `"compact-2026-09-04"`

  - `"inline-tools-2026-09-15"`

  - `"mcp-client-2026-09-15"`

  - `"ce-plugins-2026-09-01"`

  - `"spend-limit-reads-2026-09-26"`

  - `"telemetry-destinations-2026-08-11"`

  - `"webhooks-2026-10-07"`

  - `"admin-user-sign-out-2026-10-08"`

  - `"message-threads-2026-08-12"`

  - `"analytics-usage-cost-2026-08-24"`

  - `"experimental-claude-tag-2026-10-21"`

  - `"admin-ip-allowlist-2026-10-22"`

  - `"ce-claude-code-managed-settings-2026-10-06"`

  - `"ce-connectors-2026-09-16"`

  - `"ce-project-tags-2026-10-09"`

  - `"efs-2026-10-01"`

  - `"google-managed-data-controls-2026-09-01"`

  - `"mcp-client-2026-11-21"`

  - `"platform-efs-attestation-2026-11-05"`

  - `"resumption-2026-10-08"`

  - `"thinking-display-titles-2026-12-01"`

  - `"user-profiles-billing-2026-10-01"`

## Returns

- `BetaProjectTagKey object`

  One tag key the organization defined in claude.ai.

  - `type: "project_tag_key"`

    Object type. Always `project_tag_key`.

    default: project_tag_key

  - `id: string`

    ID of the tag key (prefixed `tkey_`).

  - `allow_any_value: boolean`

    Whether a project can be given a value that is not on the key's list. If `true`, it can be given any valid value except the key's archived listed values. If `false`, it can be given only the key's active listed values.

  - `allow_on_chats_and_sessions: boolean`

    Whether the tag key is also allowed on chats and sessions. Always `false` while the key is archived.

  - `archived_at: string or null`

    RFC 3339 datetime at which the tag key was archived, or `null` while it is active.

    format: date-time

  - `created_at: string`

    RFC 3339 datetime at which the tag key was created.

    format: date-time

  - `key: string`

    The key's name, as it appears in a project's `tags`.

## Errors

Any method can also return the general [HTTP errors](https://platform.claude.com/docs/en/api/errors?sdk=http).

Each code below is the value of `error.details.error_code` in the response body.

- `cmek_key_disabled` (HTTP status 400)

  The workspace's customer-managed encryption key is disabled or revoked. Re-enable the key, then retry.

- `sandbox_egress_restricted` (HTTP status 403)

  The request came from a Claude sandbox with restricted network access, which is not allowed to make this request. Send it from outside the sandbox, or from a sandbox with unrestricted network access.

## Example

```bash
curl https://api.anthropic.com/v1/organizations/apps/project_tag_keys/$PROJECT_TAG_KEY_ID \
    -H 'anthropic-version: 2026-10-21' \
    -H 'anthropic-beta: ce-project-tags-2026-10-09' \
    -H "Authorization: Bearer $ANTHROPIC_API_KEY"
```

### Response (200)

```json
{
  "id": "id",
  "allow_any_value": true,
  "allow_on_chats_and_sessions": true,
  "archived_at": "2019-12-27T18:11:19.117Z",
  "created_at": "2019-12-27T18:11:19.117Z",
  "key": "key",
  "type": "project_tag_key"
}
```