---
title: Get Project Tags
url: https://platform.claude.com/docs/en/api/beta/organization/apps/projects/tags/retrieve
---

# Get Project Tags

**GET** `/v1/organizations/apps/projects/{claude_project_id}/tags`

Retrieve a project's tags.

Not every project can have tags. See [Which projects can have tags](https://platform.claude.com/docs/en/manage-claude/project-tags?sdk=http#which-projects-can-have-tags).

**Accepted credentials:** an organization-level Admin API key with the `read:project_tags` scope.

Every request must include the beta header `anthropic-beta: ce-project-tags-2026-10-09`. The SDKs and the `ant` CLI send it for you. A request without it, or from an organization that doesn't have access to project tags, returns `404`. The Admin API for project tags is in beta for eligible Claude Enterprise organizations. See [Before you begin](https://platform.claude.com/docs/en/manage-claude/project-tags?sdk=http#before-you-begin).

## Path parameters

- `claude_project_id: string`

  ID of the project. Treat it as an opaque string. These endpoints don't list projects. To get the ID, see [Find a project's ID](https://platform.claude.com/docs/en/manage-claude/project-tags?sdk=http#find-a-projects-id).

## Headers

- `"anthropic-version": optional string`

  The version of the Claude API you want to use.

  Read more about versioning and our version history [here](https://platform.claude.com/docs/en/api/versioning?sdk=http).

- `"anthropic-beta": array of AnthropicBeta`

  This endpoint is in beta: requests must send `ce-project-tags-2026-10-09` in this header.

  - `string`

  - `"computer-use-2024-10-22"`

  - `"computer-use-2025-01-24"`

  - `"output-128k-2025-02-19"`

  - `"mcp-client-2025-04-04"`

  - `"mcp-client-2025-11-20"`

  - `"dev-full-thinking-2025-05-14"`

  - `"interleaved-thinking-2025-05-14"`

  - `"code-execution-2025-05-22"`

  - `"context-1m-2025-08-07"`

  - `"context-management-2025-06-27"`

  - `"model-context-window-exceeded-2025-08-26"`

  - `"fast-mode-2026-02-01"`

  - `"output-300k-2026-03-24"`

  - `"user-profiles-2026-03-24"`

  - `"user-profiles-2026-08-18"`

  - `"user-profiles-2026-09-04"`

  - `"advisor-tool-2026-03-01"`

  - `"managed-agents-2026-04-01"`

  - `"dreaming-2026-04-21"`

  - `"thinking-token-count-2026-05-13"`

  - `"server-side-fallback-2026-06-01"`

  - `"server-side-fallback-2026-07-01"`

  - `"fallback-credit-2026-06-01"`

  - `"fallback-credit-2026-07-01"`

  - `"agent-memory-2026-07-22"`

  - `"mid-conversation-tool-changes-2026-07-01"`

  - `"compact-2026-01-12"`

  - `"computer-use-2025-11-24"`

  - `"mcp-tunnels-2026-06-22"`

  - `"structured-outputs-2025-11-13"`

  - `"task-budgets-2026-03-13"`

  - `"thinking-display-updates-2026-08-18"`

  - `"mid-conversation-output-config-2026-07-01"`

  - `"thinking-binding-controls-2026-08-01"`

  - `"mid-conversation-system-clear-at-2026-08-21"`

  - `"compact-2026-09-04"`

  - `"inline-tools-2026-09-15"`

  - `"mcp-client-2026-09-15"`

  - `"ce-plugins-2026-09-01"`

  - `"spend-limit-reads-2026-09-26"`

  - `"telemetry-destinations-2026-08-11"`

  - `"webhooks-2026-10-07"`

  - `"admin-user-sign-out-2026-10-08"`

  - `"message-threads-2026-08-12"`

  - `"analytics-usage-cost-2026-08-24"`

  - `"experimental-claude-tag-2026-10-21"`

  - `"admin-ip-allowlist-2026-10-22"`

  - `"ce-claude-code-managed-settings-2026-10-06"`

  - `"ce-connectors-2026-09-16"`

  - `"ce-project-tags-2026-10-09"`

  - `"efs-2026-10-01"`

  - `"google-managed-data-controls-2026-09-01"`

  - `"mcp-client-2026-11-21"`

  - `"platform-efs-attestation-2026-11-05"`

  - `"resumption-2026-10-08"`

  - `"thinking-display-titles-2026-12-01"`

  - `"user-profiles-billing-2026-10-01"`

## Returns

- `BetaProjectTags object`

  A project's tags.

  - `type: "project_tags"`

    Object type. Always `project_tags`.

    default: project_tags

  - `claude_project_id: string`

    The project's ID. Treat it as an opaque string.

  - `tags: map[string]`

    The project's tags. Each name is a tag key's `key`, and each value is the project's value for that key. Archived keys are included. A key with no value is absent, and the object is empty when the project has no tags.

## Errors

Any method can also return the general [HTTP errors](https://platform.claude.com/docs/en/api/errors?sdk=http).

Each code below is the value of `error.details.error_code` in the response body.

- `cmek_key_disabled` (HTTP status 400)

  The workspace's customer-managed encryption key is disabled or revoked. Re-enable the key, then retry.

- `sandbox_egress_restricted` (HTTP status 403)

  The request came from a Claude sandbox with restricted network access, which is not allowed to make this request. Send it from outside the sandbox, or from a sandbox with unrestricted network access.

## Example

```bash
curl https://api.anthropic.com/v1/organizations/apps/projects/$CLAUDE_PROJECT_ID/tags \
    -H 'anthropic-version: 2026-10-21' \
    -H 'anthropic-beta: ce-project-tags-2026-10-09' \
    -H "Authorization: Bearer $ANTHROPIC_API_KEY"
```

### Response (200)

```json
{
  "claude_project_id": "claude_project_id",
  "tags": {
    "foo": "string"
  },
  "type": "project_tags"
}
```