---
title: Get Project Usage
url: https://platform.claude.com/docs/en/api/beta/organization/analytics/projects/list
---

# Get Project Usage

**GET** `/v1/organizations/analytics/projects`

Get per-project activity for a given day, with cursor-based pagination.

Returns activity metrics for each project in the new projects experience,
sorted by project ID. Classic projects are reported by
`/apps/chat/projects` instead. Use `group_by[]` to break projects out per
member or per RBAC group, and `filter[]` to scope results; the parameter
descriptions list the supported dimensions. Available to organizations on
a Claude Enterprise plan. Requires an API key with the `read:analytics`
scope.

## Query parameters

- `date: optional string`

  UTC date in YYYY-MM-DD format. The day to get project activity for. Data is typically available with a 1-day lag (varies by query; the error for a too-recent date names the latest available day) and may be revised by a few percent over the following days. No earlier than 2026-01-01.

  format: date

- `ending_date: optional string`

  UTC date in YYYY-MM-DD format. End of the date range (exclusive); only valid with `starting_date`. Data is typically available with a 1-day lag (varies by query; the error for a too-recent date names the latest available day), so this can be at most today — which is also the default when omitted, resolved once when the first page is served and reused for the rest of the pagination sequence. At most 366 days after `starting_date`.

  format: date

- `"filter[]": optional array of string`

  Filters as `dimension:value`, e.g. `filter[]=rbac_group_id:{id}`. Repeat the param for OR within a dimension and across dimensions for AND. Supported dimensions on this endpoint: `project_id`, `rbac_group_id`, `user_id`. Value forms: `project_id` takes a tagged project id (`chan_...`); `rbac_group_id` takes the tagged id (`rbac_group_...`, as emitted in responses and by the spend-limits API) or a bare group UUID, and matches users who held the group at any point during each covered UTC day (time-of-usage attribution); `user_id` takes a tagged user id (`user_...`), as emitted in responses. An unsupported dimension returns 400. At most 100 entries.

  maxItems: 100

- `"group_by[]": optional array of BetaAnalyticsSessionProjectGroupBy`

  Dimensions to break results out by (e.g. `group_by[]=user_id`). Supported on this endpoint: `rbac_group_id`, `user_id`. Grouped rows carry the requested dimension values as additional fields and paginate like ungrouped responses via `next_page`; an unsupported dimension returns 400. `rbac_group_id` attributes a user to every group they held at any point during each covered UTC day, so grouped rows are not an exclusive partition and can sum above org-level totals. At most 100 entries.

  maxItems: 100

  - `"rbac_group_id"`

  - `"user_id"`

- `limit: optional number`

  Number of results per page (1-1000, default 100).

  minimum: 1, maximum: 1000

- `order: optional BetaAnalyticsOrder`

  Sort direction: `asc` or `desc`. Defaults to `asc` for the endpoint's sort column and to `desc` when `order_by` names a metric (a top-N ranking). Applies to `order_by`, or to the endpoint's default sort field when `order_by` is omitted.

  - `"asc"`

  - `"desc"`

- `order_by: optional string`

  Sort field. Supported on this endpoint: `project_id`, `attributed_list_price`, `estimated_overage_spend`. An unsupported value returns 400. The default is `project_id`. Sending it, or `order` without `order_by`, returns 400 if the request also has `group_by[]` or a filter on `rbac_group_id` or `user_id`. `attributed_list_price` and `estimated_overage_spend` can be used only with `starting_date`.

- `page: optional string`

  Opaque cursor from a previous response's `next_page` field.

- `starting_date: optional string`

  UTC date in YYYY-MM-DD format. Start of a date range (inclusive). Enables rollup mode: one row per entity aggregated over the whole range — addable counters are summed across days, and a distinct count is never summed where summing could double-count (a field's range value is recomputed exactly over the window, approximate with typical error under 2%, null, or — for the creation-event counts, whose per-day values cannot overlap — a per-day sum that is itself exact; each field's own description says which). Use either `date` or `starting_date`, not both. Data is typically available with a 1-day lag (varies by query; the error for a too-recent date names the latest available day) and may be revised by a few percent over the following days. No earlier than 2026-01-01.

  format: date

## Headers

- `"anthropic-version": optional string`

  The version of the Claude API you want to use.

  Read more about versioning and our version history [here](https://platform.claude.com/docs/en/api/versioning?sdk=http).

## Returns

- `data: array of BetaAnalyticsSessionProjectActivity`

  - `attributed_list_price: string or null`

    List-price (rate-card) value of the requests sessions made in this project, as a decimal string in the minor unit of `currency`. Undiscounted, and it does not tie to billed spend. Null under the same conditions as `estimated_overage_spend`.

  - `created_at: string or null`

    Project creation timestamp in RFC 3339 format. Null if no creation was recorded.

    format: date-time

  - `created_by: BetaAnalyticsProjectCreatorActor or null`

    User who created the project. Null if no creation was recorded, or if the creator's account no longer exists.

    - `type: "user_actor"`

      Actor type. Always `user_actor`.

      default: user_actor

    - `email_address: string`

      Email address of the user

    - `user_id: string`

      Tagged user identifier (e.g. `user_...`)

  - `currency: string or null`

    Currency for this row's monetary fields (`estimated_overage_spend` and `attributed_list_price`), as an uppercase ISO-4217 code. Always "USD" when either amount is populated; null whenever both amounts are null.

  - `distinct_session_count: number or null`

    Number of sessions (the project chat or a thread) that made at least one request to Claude. A failed or cancelled request counts only if its list price is above zero. Null on aggregated rows where a distinct count cannot be computed.

  - `distinct_user_count: number`

    Number of distinct users with activity in the project on the requested day, or, in date-range mode, over the requested window — recomputed as an exact distinct count over the window, never a sum of per-day values. A user has activity if they sent a message, or if a session or routine they started made a request to Claude. A failed or cancelled request counts only if its list price is above zero.

  - `estimated_overage_spend: string or null`

    Estimated overage spend attributed to this project, as a decimal string in the minor unit of `currency` (cents for USD): an allocation of each member's daily post-discount, pre-credit metered overage spend on each product these sessions billed under, across that member's projects, in proportion to the list price of the requests their sessions made in each. Usage outside a project is not represented. An estimate, not a billing number. Null when spend reporting is not enabled for this organization or spend data is temporarily unavailable. Date-range rollup mode returns the window's sum.

  - `message_count: number`

    Number of messages users sent in the project on the requested day

  - `project_id: string`

    Tagged project identifier (e.g. `chan_...`)

  - `project_name: string or null`

    Name a member gave the project. Null when there is no name to show: the project has no name, is private, is deleted, or cannot be resolved.

  - `project_status: BetaAnalyticsSessionProjectStatus or null`

    State of the project now, not on the requested day. `active` or `archived`, or null when the project is deleted or cannot be resolved. More values may be added.

    - `"active"`

    - `"archived"`

  - `product: optional string or null`

    Product the project's usage bills under for its whole life, set when the project is created: `claude_code` or `chat_cowork_unified` (Chat and Cowork unified). Omitted when the product is not known. More values may be added. Not a `group_by[]` or `filter[]` dimension here.

  - `rbac_group_id: optional string or null`

    Tagged RBAC group identifier (`rbac_group_...`), matching the spend-limits API spelling. Present only when the request grouped by `rbac_group_id`.

  - `rbac_group_name: optional string or null`

    Resolved RBAC group display name, alongside `rbac_group_id` when name resolution is available. Null if the group has been deleted or its name could not be resolved; `rbac_group_id` remains the stable key.

  - `user_id: optional string or null`

    Tagged user identifier (e.g. `user_...`). Present only when the request grouped by `user_id`.

- `next_page: string or null`

  Opaque cursor for the next page, or null if no more results

## Example

```bash
curl https://api.anthropic.com/v1/organizations/analytics/projects \
    -H 'anthropic-version: 2026-10-21' \
    -H "Authorization: Bearer $ANTHROPIC_API_KEY"
```

### Response (200)

```json
{
  "data": [
    {
      "attributed_list_price": "attributed_list_price",
      "created_at": "2019-12-27T18:11:19.117Z",
      "created_by": {
        "email_address": "email_address",
        "type": "user_actor",
        "user_id": "user_id"
      },
      "currency": "currency",
      "distinct_session_count": 0,
      "distinct_user_count": 0,
      "estimated_overage_spend": "estimated_overage_spend",
      "message_count": 0,
      "project_id": "project_id",
      "project_name": "project_name",
      "project_status": "active",
      "product": "product",
      "rbac_group_id": "rbac_group_id",
      "rbac_group_name": "rbac_group_name",
      "user_id": "user_id"
    }
  ],
  "next_page": "next_page"
}
```