---
title: Get Queue Statistics
url: https://platform.claude.com/docs/en/api/beta/environments/work/stats
---

# Get Queue Statistics

**GET** `/v1/environments/{environment_id}/work/stats`

Get statistics about the work queue for an environment.

## Path parameters

- `environment_id: string`

## Headers

- `"anthropic-version": optional string`

  The version of the Claude API you want to use.

  Read more about versioning and our version history [here](https://platform.claude.com/docs/en/api/versioning?sdk=http).

- `"anthropic-beta": optional array of AnthropicBeta`

  Optional header to specify the beta version(s) you want to use.

  - `string`

  - `"computer-use-2024-10-22"`

  - `"computer-use-2025-01-24"`

  - `"output-128k-2025-02-19"`

  - `"mcp-client-2025-04-04"`

  - `"mcp-client-2025-11-20"`

  - `"dev-full-thinking-2025-05-14"`

  - `"interleaved-thinking-2025-05-14"`

  - `"code-execution-2025-05-22"`

  - `"context-1m-2025-08-07"`

  - `"context-management-2025-06-27"`

  - `"model-context-window-exceeded-2025-08-26"`

  - `"fast-mode-2026-02-01"`

  - `"output-300k-2026-03-24"`

  - `"user-profiles-2026-03-24"`

  - `"user-profiles-2026-08-18"`

  - `"user-profiles-2026-09-04"`

  - `"advisor-tool-2026-03-01"`

  - `"managed-agents-2026-04-01"`

  - `"dreaming-2026-04-21"`

  - `"thinking-token-count-2026-05-13"`

  - `"server-side-fallback-2026-06-01"`

  - `"server-side-fallback-2026-07-01"`

  - `"fallback-credit-2026-06-01"`

  - `"fallback-credit-2026-07-01"`

  - `"agent-memory-2026-07-22"`

  - `"mid-conversation-tool-changes-2026-07-01"`

  - `"compact-2026-01-12"`

  - `"computer-use-2025-11-24"`

  - `"mcp-tunnels-2026-06-22"`

  - `"structured-outputs-2025-11-13"`

  - `"task-budgets-2026-03-13"`

  - `"thinking-display-updates-2026-08-18"`

  - `"mid-conversation-output-config-2026-07-01"`

  - `"thinking-binding-controls-2026-08-01"`

  - `"mid-conversation-system-clear-at-2026-08-21"`

  - `"compact-2026-09-04"`

  - `"inline-tools-2026-09-15"`

  - `"mcp-client-2026-09-15"`

  - `"ce-plugins-2026-09-01"`

  - `"spend-limit-reads-2026-09-26"`

  - `"telemetry-destinations-2026-08-11"`

  - `"webhooks-2026-10-07"`

  - `"admin-user-sign-out-2026-10-08"`

  - `"message-threads-2026-08-12"`

  - `"analytics-usage-cost-2026-08-24"`

  - `"experimental-claude-tag-2026-10-21"`

  - `"admin-ip-allowlist-2026-10-22"`

  - `"ce-claude-code-managed-settings-2026-10-06"`

  - `"ce-connectors-2026-09-16"`

  - `"ce-project-tags-2026-10-09"`

  - `"efs-2026-10-01"`

  - `"google-managed-data-controls-2026-09-01"`

  - `"mcp-client-2026-11-21"`

  - `"platform-efs-attestation-2026-11-05"`

  - `"resumption-2026-10-08"`

  - `"thinking-display-titles-2026-12-01"`

  - `"user-profiles-billing-2026-10-01"`

- `"anthropic-workspace-id": optional string`

  Optional header to select the Workspace for this request. The value is a Workspace ID (for example, `wrkspc_011CZkZaBF1tNoB5wlCeusgy`).

  Only needed for credentials that can act on more than one Workspace. A credential that belongs to a specific Workspace may omit it; if sent, it must match that Workspace.

## Returns

- `BetaSelfHostedWorkQueueStats object`

  Statistics about the work queue for an environment.

  - `type: "work_queue_stats"`

    The type of object

    default: work_queue_stats

  - `depth: number`

    Number of work items waiting to be picked up

  - `oldest_queued_at: string or null`

    RFC 3339 timestamp of oldest item in the work stream (includes both queued and pending items), null if stream empty

  - `pending: number`

    Number of work items being processed (polled but not acknowledged)

    default: 0

  - `workers_polling: number or null`

    Number of workers that have polled for work in the last 30 seconds. Requires worker_id to be sent with poll requests.

## Errors

Any method can also return the general [HTTP errors](https://platform.claude.com/docs/en/api/errors?sdk=http).

Each code below is the value of `error.details.error_code` in the response body.

- `claude_code_key_creator_not_member` (HTTP status 400)

  The API key belongs to the Claude Code workspace, and the user who created it is no longer a member of the organization or of that workspace.

- `organization_on_hold` (HTTP status 400)

  Anthropic has disabled the organization for trust and safety reasons. An organization disabled for any other reason, such as billing, does not get this code. `appeal_url`, when present, is where the organization can appeal.

## Example

```bash
curl https://api.anthropic.com/v1/environments/$ENVIRONMENT_ID/work/stats \
    -H 'anthropic-version: 2026-10-21' \
    -H 'anthropic-beta: managed-agents-2026-04-01' \
    -H "Authorization: Bearer $ANTHROPIC_API_KEY"
```

### Response (200)

```json
{
  "depth": 0,
  "oldest_queued_at": "oldest_queued_at",
  "pending": 0,
  "type": "work_queue_stats",
  "workers_polling": 0
}
```

## Example (Claude Platform on AWS)

```bash
curl https://aws-external-anthropic.$AWS_REGION.api.aws/v1/environments/$ENVIRONMENT_ID/work/stats \
    -H 'anthropic-version: 2026-10-21' \
    -H 'anthropic-beta: managed-agents-2026-04-01' \
    --aws-sigv4 "aws:amz:$AWS_REGION:aws-external-anthropic" \
    --user "$AWS_ACCESS_KEY_ID:$AWS_SECRET_ACCESS_KEY" \
    -H "x-amz-security-token: $AWS_SESSION_TOKEN" \
    -H "anthropic-workspace-id: $ANTHROPIC_AWS_WORKSPACE_ID"
```

## Example (Google Cloud, Anthropic managed)

```bash
curl https://claude.googleapis.com/v1/projects/$ANTHROPIC_GOOGLE_CLOUD_PROJECT/locations/global/workspaces/$ANTHROPIC_GOOGLE_CLOUD_WORKSPACE_ID/invoke/v1/environments/$ENVIRONMENT_ID/work/stats \
    -H 'anthropic-version: 2026-10-21' \
    -H 'anthropic-beta: managed-agents-2026-04-01' \
    -H "Authorization: Bearer $(gcloud auth application-default print-access-token)"
```