---
title: Get RBAC Group
url: https://platform.claude.com/docs/en/api/beta/organization/rbac_groups/retrieve
---

# Get RBAC Group

**GET** `/v1/organizations/rbac_groups/{rbac_group_id}`

Retrieve an RBAC Group by ID.

The RBAC Groups API is available to Claude Enterprise organizations only.

## Path parameters

- `rbac_group_id: string`

  ID of the RBAC Group.

## Headers

- `"anthropic-version": optional string`

  The version of the Claude API you want to use.

  Read more about versioning and our version history [here](https://platform.claude.com/docs/en/api/versioning?sdk=http).

## Returns

- `BetaRBACGroup object`

  - `type: "rbac_group"`

    Object type.

    For RBAC Groups, this is always `"rbac_group"`.

    default: rbac_group

  - `id: string`

    ID of the RBAC Group.

  - `created_at: string`

    RFC 3339 timestamp of when the RBAC Group was created.

    format: date-time

  - `name: string`

    Name of the RBAC Group. Not uniqueness-enforced.

  - `role_ids: array of string or null`

    RBAC Role IDs attached to this RBAC Group. Role attachment is managed in the admin settings and is read-only on this API. `null` means role data was temporarily unavailable — retry to distinguish from an empty list.

  - `source_type: "direct" or "scim"`

    How the RBAC Group was created: `"direct"` for groups created directly (for example, in the organization's admin settings), `"scim"` for groups provisioned by the identity provider.

    - `"direct"`

    - `"scim"`

  - `updated_at: string`

    RFC 3339 timestamp of when the RBAC Group was last updated.

    format: date-time

## Example

```bash
curl https://api.anthropic.com/v1/organizations/rbac_groups/$RBAC_GROUP_ID \
    -H 'anthropic-version: 2026-10-21' \
    -H "Authorization: Bearer $ANTHROPIC_API_KEY"
```

### Response (200)

```json
{
  "id": "rbac_group_012rppKaSVsmTo6NqRDXQXNF",
  "created_at": "2024-10-30T23:58:27.427722Z",
  "name": "Engineering",
  "role_ids": [
    "rbac_role_016J8xVtKpDq3Wy9ZmN2hR4s"
  ],
  "source_type": "direct",
  "type": "rbac_group",
  "updated_at": "2024-10-30T23:58:27.427722Z"
}
```