---
title: Get RBAC Group Claude Code Managed Settings
url: https://platform.claude.com/docs/en/api/beta/organization/claude_code/managed_settings/rbac_groups/retrieve
---

# Get RBAC Group Claude Code Managed Settings

**GET** `/v1/organizations/claude_code/managed_settings/rbac_groups/{rbac_group_id}`

Retrieve an RBAC Group's Claude Code managed settings.

**Accepted credentials:** an organization-level Admin API key with the `read:claude_code_managed_settings` scope.

Every request must include the beta header `anthropic-beta: ce-claude-code-managed-settings-2026-10-06`. A request without it, or from an organization not enabled for this beta, returns `404`. The Claude Code Managed Settings API is in beta and is available to Claude Enterprise organizations only.

## Path parameters

- `rbac_group_id: string`

  The RBAC Group's ID, prefixed `rbac_group_`.

## Headers

- `"anthropic-version": optional string`

  The version of the Claude API you want to use.

  Read more about versioning and our version history [here](https://platform.claude.com/docs/en/api/versioning?sdk=http).

- `"anthropic-beta": array of AnthropicBeta`

  This endpoint is in beta: requests must send `ce-claude-code-managed-settings-2026-10-06` in this header.

  - `string`

  - `"computer-use-2024-10-22"`

  - `"computer-use-2025-01-24"`

  - `"output-128k-2025-02-19"`

  - `"mcp-client-2025-04-04"`

  - `"mcp-client-2025-11-20"`

  - `"dev-full-thinking-2025-05-14"`

  - `"interleaved-thinking-2025-05-14"`

  - `"code-execution-2025-05-22"`

  - `"context-1m-2025-08-07"`

  - `"context-management-2025-06-27"`

  - `"model-context-window-exceeded-2025-08-26"`

  - `"fast-mode-2026-02-01"`

  - `"output-300k-2026-03-24"`

  - `"user-profiles-2026-03-24"`

  - `"user-profiles-2026-08-18"`

  - `"user-profiles-2026-09-04"`

  - `"advisor-tool-2026-03-01"`

  - `"managed-agents-2026-04-01"`

  - `"dreaming-2026-04-21"`

  - `"thinking-token-count-2026-05-13"`

  - `"server-side-fallback-2026-06-01"`

  - `"server-side-fallback-2026-07-01"`

  - `"fallback-credit-2026-06-01"`

  - `"fallback-credit-2026-07-01"`

  - `"agent-memory-2026-07-22"`

  - `"mid-conversation-tool-changes-2026-07-01"`

  - `"compact-2026-01-12"`

  - `"computer-use-2025-11-24"`

  - `"mcp-tunnels-2026-06-22"`

  - `"structured-outputs-2025-11-13"`

  - `"task-budgets-2026-03-13"`

  - `"thinking-display-updates-2026-08-18"`

  - `"mid-conversation-output-config-2026-07-01"`

  - `"thinking-binding-controls-2026-08-01"`

  - `"mid-conversation-system-clear-at-2026-08-21"`

  - `"compact-2026-09-04"`

  - `"inline-tools-2026-09-15"`

  - `"mcp-client-2026-09-15"`

  - `"ce-plugins-2026-09-01"`

  - `"spend-limit-reads-2026-09-26"`

  - `"telemetry-destinations-2026-08-11"`

  - `"webhooks-2026-10-07"`

  - `"admin-user-sign-out-2026-10-08"`

  - `"message-threads-2026-08-12"`

  - `"analytics-usage-cost-2026-08-24"`

  - `"experimental-claude-tag-2026-10-21"`

  - `"admin-ip-allowlist-2026-10-22"`

  - `"ce-claude-code-managed-settings-2026-10-06"`

  - `"ce-connectors-2026-09-16"`

  - `"ce-project-tags-2026-10-09"`

  - `"efs-2026-10-01"`

  - `"google-managed-data-controls-2026-09-01"`

  - `"mcp-client-2026-11-21"`

  - `"platform-efs-attestation-2026-11-05"`

  - `"resumption-2026-10-08"`

  - `"thinking-display-titles-2026-12-01"`

  - `"user-profiles-billing-2026-10-01"`

## Returns

- `BetaClaudeCodeRBACGroupManagedSettings object`

  - `type: "claude_code_rbac_group_managed_settings"`

    Always `claude_code_rbac_group_managed_settings`.

    default: claude_code_rbac_group_managed_settings

  - `created_at: string`

    When the settings document this group uses was first stored, in RFC 3339 format. This can be earlier than when the group got its settings, and it changes if the group gets a different document.

    format: date-time

  - `rbac_group_id: string`

    The RBAC Group's ID, prefixed `rbac_group_`.

  - `rbac_group_status: BetaClaudeCodeRBACGroupStatus`

    Whether the group is still one of the organization's RBAC Groups. Its `type` is `active` if it is, `deleted` if it is not, and `unknown` if that cannot be checked right now. A deleted group's settings stay in `rbac_group_order` but match no member.

    - `BetaClaudeCodeRBACGroupStatusActive object`

      - `type: "active"`

        Always `active`.

        default: active

    - `BetaClaudeCodeRBACGroupStatusDeleted object`

      - `type: "deleted"`

        Always `deleted`.

        default: deleted

    - `BetaClaudeCodeRBACGroupStatusUnknown object`

      - `type: "unknown"`

        Always `unknown`.

        default: unknown

  - `settings: map[unknown] or null`

    The group's settings document, or `null` if it can no longer be read. Replacing it fixes this.

  - `updated_at: string`

    When this group's settings or its position in the order last changed, in RFC 3339 format. Its position changes whenever the number of groups ahead of it changes.

    format: date-time

## Errors

Any method can also return the general [HTTP errors](https://platform.claude.com/docs/en/api/errors?sdk=http).

Each code below is the value of `error.details.error_code` in the response body.

- `cmek_feature_unsupported` (HTTP status 400)

  This stored settings document currently cannot be read or replaced. Contact support, or, if you no longer need these settings, delete the group's settings or clear the default.

- `cmek_key_disabled` (HTTP status 400)

  The workspace's customer-managed encryption key is disabled or revoked. Re-enable the key, then retry.

- `rbac_group_managed_settings_not_found` (HTTP status 404)

  This RBAC Group has no Claude Code managed settings.

## Example

```bash
curl https://api.anthropic.com/v1/organizations/claude_code/managed_settings/rbac_groups/$RBAC_GROUP_ID \
    -H 'anthropic-version: 2026-10-21' \
    -H 'anthropic-beta: ce-claude-code-managed-settings-2026-10-06' \
    -H "Authorization: Bearer $ANTHROPIC_API_KEY"
```

### Response (200)

```json
{
  "created_at": "2019-12-27T18:11:19.117Z",
  "rbac_group_id": "rbac_group_012rppKaSVsmTo6NqRDXQXNF",
  "rbac_group_status": {
    "type": "active"
  },
  "settings": {
    "foo": "bar"
  },
  "type": "claude_code_rbac_group_managed_settings",
  "updated_at": "2019-12-27T18:11:19.117Z"
}
```