---
title: Get RBAC Group Default Claude Code Managed Settings
url: https://platform.claude.com/docs/en/api/beta/organization/claude_code/managed_settings/rbac_group_default/retrieve
---

# Get RBAC Group Default Claude Code Managed Settings

**GET** `/v1/organizations/claude_code/managed_settings/rbac_group_default`

Retrieve the default Claude Code managed settings, which members who belong to no RBAC Group in `rbac_group_order` receive in `rbac_groups` mode.

**Accepted credentials:** an organization-level Admin API key with the `read:claude_code_managed_settings` scope.

Every request must include the beta header `anthropic-beta: ce-claude-code-managed-settings-2026-10-06`. A request without it, or from an organization not enabled for this beta, returns `404`. The Claude Code Managed Settings API is in beta and is available to Claude Enterprise organizations only.

## Headers

- `"anthropic-version": optional string`

  The version of the Claude API you want to use.

  Read more about versioning and our version history [here](https://platform.claude.com/docs/en/api/versioning?sdk=http).

- `"anthropic-beta": array of AnthropicBeta`

  This endpoint is in beta: requests must send `ce-claude-code-managed-settings-2026-10-06` in this header.

  - `string`

  - `"computer-use-2024-10-22"`

  - `"computer-use-2025-01-24"`

  - `"output-128k-2025-02-19"`

  - `"mcp-client-2025-04-04"`

  - `"mcp-client-2025-11-20"`

  - `"dev-full-thinking-2025-05-14"`

  - `"interleaved-thinking-2025-05-14"`

  - `"code-execution-2025-05-22"`

  - `"context-1m-2025-08-07"`

  - `"context-management-2025-06-27"`

  - `"model-context-window-exceeded-2025-08-26"`

  - `"fast-mode-2026-02-01"`

  - `"output-300k-2026-03-24"`

  - `"user-profiles-2026-03-24"`

  - `"user-profiles-2026-08-18"`

  - `"user-profiles-2026-09-04"`

  - `"advisor-tool-2026-03-01"`

  - `"managed-agents-2026-04-01"`

  - `"dreaming-2026-04-21"`

  - `"thinking-token-count-2026-05-13"`

  - `"server-side-fallback-2026-06-01"`

  - `"server-side-fallback-2026-07-01"`

  - `"fallback-credit-2026-06-01"`

  - `"fallback-credit-2026-07-01"`

  - `"agent-memory-2026-07-22"`

  - `"mid-conversation-tool-changes-2026-07-01"`

  - `"compact-2026-01-12"`

  - `"computer-use-2025-11-24"`

  - `"mcp-tunnels-2026-06-22"`

  - `"structured-outputs-2025-11-13"`

  - `"task-budgets-2026-03-13"`

  - `"thinking-display-updates-2026-08-18"`

  - `"mid-conversation-output-config-2026-07-01"`

  - `"thinking-binding-controls-2026-08-01"`

  - `"mid-conversation-system-clear-at-2026-08-21"`

  - `"compact-2026-09-04"`

  - `"inline-tools-2026-09-15"`

  - `"mcp-client-2026-09-15"`

  - `"ce-plugins-2026-09-01"`

  - `"spend-limit-reads-2026-09-26"`

  - `"telemetry-destinations-2026-08-11"`

  - `"webhooks-2026-10-07"`

  - `"admin-user-sign-out-2026-10-08"`

  - `"message-threads-2026-08-12"`

  - `"analytics-usage-cost-2026-08-24"`

  - `"experimental-claude-tag-2026-10-21"`

  - `"admin-ip-allowlist-2026-10-22"`

  - `"ce-claude-code-managed-settings-2026-10-06"`

  - `"ce-connectors-2026-09-16"`

  - `"ce-project-tags-2026-10-09"`

  - `"efs-2026-10-01"`

  - `"google-managed-data-controls-2026-09-01"`

  - `"mcp-client-2026-11-21"`

  - `"platform-efs-attestation-2026-11-05"`

  - `"resumption-2026-10-08"`

  - `"thinking-display-titles-2026-12-01"`

  - `"user-profiles-billing-2026-10-01"`

## Returns

- `BetaClaudeCodeRBACGroupDefaultManagedSettings object`

  - `type: "claude_code_rbac_group_default_managed_settings"`

    Always `claude_code_rbac_group_default_managed_settings`.

    default: claude_code_rbac_group_default_managed_settings

  - `settings: map[unknown] or null`

    The default settings document, or `null` if none are set or the document can no longer be read. To tell these apart, `updated_at` is `null` only when none are set. An unreadable document stays `null` until it is replaced.

  - `updated_at: string or null`

    When the default settings last changed, in RFC 3339 format, or `null` if none are set.

    format: date-time

## Errors

Any method can also return the general [HTTP errors](https://platform.claude.com/docs/en/api/errors?sdk=http).

Each code below is the value of `error.details.error_code` in the response body.

- `cmek_feature_unsupported` (HTTP status 400)

  This stored settings document currently cannot be read or replaced. Contact support, or, if you no longer need these settings, delete the group's settings or clear the default.

- `cmek_key_disabled` (HTTP status 400)

  The workspace's customer-managed encryption key is disabled or revoked. Re-enable the key, then retry.

## Example

```bash
curl https://api.anthropic.com/v1/organizations/claude_code/managed_settings/rbac_group_default \
    -H 'anthropic-version: 2026-10-21' \
    -H 'anthropic-beta: ce-claude-code-managed-settings-2026-10-06' \
    -H "Authorization: Bearer $ANTHROPIC_API_KEY"
```

### Response (200)

```json
{
  "settings": {
    "foo": "bar"
  },
  "type": "claude_code_rbac_group_default_managed_settings",
  "updated_at": "2019-12-27T18:11:19.117Z"
}
```