---
title: Get RBAC Role
url: https://platform.claude.com/docs/en/api/beta/organization/rbac_roles/retrieve
---

# Get RBAC Role

**GET** `/v1/organizations/rbac_roles/{rbac_role_id}`

Retrieve an RBAC Role by ID.

The RBAC Roles API is available to Claude Enterprise organizations only.

## Path parameters

- `rbac_role_id: string`

  ID of the RBAC Role.

## Headers

- `"anthropic-version": optional string`

  The version of the Claude API you want to use.

  Read more about versioning and our version history [here](https://platform.claude.com/docs/en/api/versioning?sdk=http).

## Returns

- `BetaRBACRole object`

  - `type: "rbac_role"`

    Object type.

    For RBAC Roles, this is always `"rbac_role"`.

    default: rbac_role

  - `id: string`

    ID of the RBAC Role.

  - `created_at: string`

    RFC 3339 datetime string indicating when the RBAC Role was created.

    format: date-time

  - `display_name: string`

    Name of the RBAC Role. For a built-in role, this is Anthropic's name for the access that the role grants. Anthropic may change this name, so to keep a lasting reference to a role, store its `id`.

  - `source: BetaRBACRoleSource`

    Whether the RBAC Role is built-in or custom. More values of `type` may be added, so do not treat every role that is not `built_in` as `custom`.

    - `BetaRBACRoleSourceBuiltIn object`

      - `type: "built_in"`

        Anthropic provisions the RBAC Role, and the organization's administrators cannot change or delete it.

        default: built_in

    - `BetaRBACRoleSourceCustom object`

      - `type: "custom"`

        The organization's administrators can change and delete the RBAC Role.

        default: custom

  - `updated_at: string`

    RFC 3339 datetime string indicating when the RBAC Role was last updated.

    format: date-time

## Errors

Any method can also return the general [HTTP errors](https://platform.claude.com/docs/en/api/errors?sdk=http).

Each code below is the value of `error.details.error_code` in the response body.

- `organization_type_not_supported` (HTTP status 400)

  The endpoint does not support the organization's type. Each endpoint's description says which organization types it supports.

- `parent_organization_required` (HTTP status 400)

  The endpoint serves only organizations that belong to a parent organization, and this organization belongs to none.

- `rbac_role_not_found` (HTTP status 404)

  No RBAC Role with this ID was found.

## Example

```bash
curl https://api.anthropic.com/v1/organizations/rbac_roles/$RBAC_ROLE_ID \
    -H 'anthropic-version: 2026-10-21' \
    -H "Authorization: Bearer $ANTHROPIC_API_KEY"
```

### Response (200)

```json
{
  "id": "rbac_role_016J8xVtKpDq3Wy9ZmN2hR4s",
  "created_at": "2024-10-30T23:58:27.427722Z",
  "display_name": "Project Editor",
  "source": {
    "type": "built_in"
  },
  "type": "rbac_role",
  "updated_at": "2024-10-30T23:58:27.427722Z"
}
```