---
title: Get Review Case
url: https://platform.claude.com/docs/en/api/beta/compliance/review/cases/retrieve
---

# Get Review Case

**GET** `/v1/compliance/review/cases/{case_id}`

Read one review case.

A case that the API key can't reach, or that Anthropic hasn't sent, returns the same 404 as a case that doesn't exist.

An Admin API key with the `read:compliance_review_cases` scope can call this endpoint.

## Path parameters

- `case_id: string`

  The ID of the case (`rvc_...`).

## Headers

- `"anthropic-version": optional string`

  The version of the Claude API you want to use.

  Read more about versioning and our version history [here](https://platform.claude.com/docs/en/api/versioning?sdk=http).

- `"anthropic-beta": optional array of AnthropicBeta`

  Optional header to specify the beta version(s) you want to use.

  - `string`

  - `"computer-use-2024-10-22"`

  - `"computer-use-2025-01-24"`

  - `"output-128k-2025-02-19"`

  - `"mcp-client-2025-04-04"`

  - `"mcp-client-2025-11-20"`

  - `"dev-full-thinking-2025-05-14"`

  - `"interleaved-thinking-2025-05-14"`

  - `"code-execution-2025-05-22"`

  - `"context-1m-2025-08-07"`

  - `"context-management-2025-06-27"`

  - `"model-context-window-exceeded-2025-08-26"`

  - `"fast-mode-2026-02-01"`

  - `"output-300k-2026-03-24"`

  - `"user-profiles-2026-03-24"`

  - `"user-profiles-2026-08-18"`

  - `"user-profiles-2026-09-04"`

  - `"advisor-tool-2026-03-01"`

  - `"managed-agents-2026-04-01"`

  - `"dreaming-2026-04-21"`

  - `"thinking-token-count-2026-05-13"`

  - `"server-side-fallback-2026-06-01"`

  - `"server-side-fallback-2026-07-01"`

  - `"fallback-credit-2026-06-01"`

  - `"fallback-credit-2026-07-01"`

  - `"agent-memory-2026-07-22"`

  - `"mid-conversation-tool-changes-2026-07-01"`

  - `"compact-2026-01-12"`

  - `"computer-use-2025-11-24"`

  - `"mcp-tunnels-2026-06-22"`

  - `"structured-outputs-2025-11-13"`

  - `"task-budgets-2026-03-13"`

  - `"thinking-display-updates-2026-08-18"`

  - `"mid-conversation-output-config-2026-07-01"`

  - `"thinking-binding-controls-2026-08-01"`

  - `"mid-conversation-system-clear-at-2026-08-21"`

  - `"compact-2026-09-04"`

  - `"inline-tools-2026-09-15"`

  - `"mcp-client-2026-09-15"`

  - `"ce-plugins-2026-09-01"`

  - `"spend-limit-reads-2026-09-26"`

  - `"telemetry-destinations-2026-08-11"`

  - `"webhooks-2026-10-07"`

  - `"admin-user-sign-out-2026-10-08"`

  - `"message-threads-2026-08-12"`

  - `"analytics-usage-cost-2026-08-24"`

  - `"experimental-claude-tag-2026-10-21"`

  - `"admin-ip-allowlist-2026-10-22"`

  - `"ce-claude-code-managed-settings-2026-10-06"`

  - `"ce-connectors-2026-09-16"`

  - `"ce-project-tags-2026-10-09"`

  - `"efs-2026-10-01"`

  - `"google-managed-data-controls-2026-09-01"`

  - `"mcp-client-2026-11-21"`

  - `"platform-efs-attestation-2026-11-05"`

  - `"resumption-2026-10-08"`

  - `"thinking-display-titles-2026-12-01"`

  - `"user-profiles-billing-2026-10-01"`

## Returns

- `BetaComplianceReviewCase object`

  A record of an organization's messages that Anthropic flagged and sent to the organization to review. It lists the messages by ID and doesn't include their content.

  - `type: "compliance_review_case"`

    The object type, always `compliance_review_case`.

  - `id: string`

    The unique ID of the case (`rvc_...`).

  - `created_at: string`

    When Anthropic sent the case. The time you have to respond starts here.

    format: date-time

  - `enforcement_actions: array of BetaComplianceReviewCaseAction`

    The enforcement actions that Anthropic recorded on the case, oldest first. Anthropic can add actions after sending the case. An action will stay in the list even if Anthropic lifts it.

    - `BetaComplianceReviewRefusalAction object`

      At least one listed message ended in a refusal.

      - `type: "refusal"`

    - `BetaComplianceReviewWarningLetterAction object`

      Anthropic emailed the organization a warning.

      - `type: "warning_letter"`

    - `BetaComplianceReviewOrganizationBannedAction object`

      Anthropic suspended the whole organization.

      - `type: "organization_banned"`

  - `organization_id: string`

    The UUID of the organization that sent the flagged messages, which the case belongs to.

  - `policy_categories: array of BetaComplianceReviewPolicyCategory`

    Anthropic's labels for why the messages were flagged, such as `cyber` or `fraud`. There is at least one. New values can appear, so accept a value that you don't know.

    - `"cyber"`

    - `"bio"`

    - `"chem"`

    - `"radnuc"`

    - `"cgw"`

    - `"mgw"`

    - `"io"`

    - `"fraud"`

    - `"violent_extremism"`

    - `"surveillance"`

    - `"human_exploitation"`

    - `"self_harm"`

    - `"adult_content"`

    - `"reasoning_extraction"`

    - `"frontier_llm"`

    - `"compromised_key"`

    - `"benign"`

    - `"other"`

    - `"undetermined"`

  - `status: BetaComplianceReviewCaseStatus`

    Whether Anthropic is still waiting for a response.

    - `BetaComplianceReviewCaseOpen object`

      Anthropic is waiting for a response to the case.

      - `type: "open"`

    - `BetaComplianceReviewCaseClosed object`

      Anthropic has stopped waiting for a response. A closed case stays closed.

      - `type: "closed"`

      - `reason: BetaComplianceReviewCaseCloseReason`

        Why the case closed. It doesn't change afterwards.

        - `type: "responded" or "window_ended" or "ended_by_anthropic"`

          `responded` means that Anthropic recorded a response. `window_ended` means that the time to respond ended with no response. `ended_by_anthropic` means that Anthropic ended the case before that time was over. New values can appear, so accept a value that you don't know.

          - `"responded"`

          - `"window_ended"`

          - `"ended_by_anthropic"`

  - `transcripts: array of BetaComplianceReviewTranscript`

    The flagged messages. There is at least one, and the list isn't paginated.

    - `item_id: string`

      The ID of the flagged message.

    - `user_profile_id: string or null`

      The ID of the user profile that the message belongs to. Null when the message belongs to none, or when the profile can no longer be looked up.

  - `updated_at: string`

    When the case last changed. It changes when Anthropic sends the case, when the case closes, and when Anthropic sends a notice about the case.

    format: date-time

  - `workspace_id: string or null`

    The ID of the workspace that sent the flagged messages (`wrkspc_...`). Null when the messages have no workspace, and it can be null for the default workspace.

  - `enforcement_action: BetaComplianceReviewEnforcementAction or null`

    **Deprecated**: Use `enforcement_actions` instead. It also lists warnings and bans.

    The case's refusal. Null when no refusal applied to the case. This field never has another type.

    - `BetaComplianceReviewRefusalAction object`

      At least one listed message ended in a refusal.

## Example

```bash
curl https://api.anthropic.com/v1/compliance/review/cases/$CASE_ID \
    -H 'anthropic-version: 2026-10-21' \
    -H "Authorization: Bearer $ANTHROPIC_API_KEY"
```

### Response (200)

```json
{
  "id": "id",
  "created_at": "2019-12-27T18:11:19.117Z",
  "enforcement_action": {
    "type": "refusal"
  },
  "enforcement_actions": [
    {
      "type": "refusal"
    }
  ],
  "organization_id": "organization_id",
  "policy_categories": [
    "cyber"
  ],
  "status": {
    "type": "open"
  },
  "transcripts": [
    {
      "item_id": "item_id",
      "user_profile_id": "user_profile_id"
    }
  ],
  "type": "compliance_review_case",
  "updated_at": "2019-12-27T18:11:19.117Z",
  "workspace_id": "workspace_id"
}
```

## Example (Claude Platform on AWS)

```bash
curl https://aws-external-anthropic.$AWS_REGION.api.aws/v1/compliance/review/cases/$CASE_ID \
    -H 'anthropic-version: 2026-10-21' \
    --aws-sigv4 "aws:amz:$AWS_REGION:aws-external-anthropic" \
    --user "$AWS_ACCESS_KEY_ID:$AWS_SECRET_ACCESS_KEY" \
    -H "x-amz-security-token: $AWS_SESSION_TOKEN" \
    -H "anthropic-workspace-id: $ANTHROPIC_AWS_WORKSPACE_ID"
```

## Example (Google Cloud, Anthropic managed)

```bash
curl https://claude.googleapis.com/v1/projects/$ANTHROPIC_GOOGLE_CLOUD_PROJECT/locations/global/claudeOrganization/invoke/v1/compliance/review/cases/$CASE_ID \
    -H 'anthropic-version: 2026-10-21' \
    -H "Authorization: Bearer $(gcloud auth application-default print-access-token)"
```