---
title: Get Review Item
url: https://platform.claude.com/docs/en/api/beta/compliance/review/items/retrieve
---

# Get Review Item

**GET** `/v1/compliance/review/items/{item_id}`

Get a message that Anthropic flagged for your organization to review, including its request and response. If the message was recorded with a user profile, send the profile's ID in the `anthropic-user-profile-id` header.

In a Claude Console organization, use an OAuth token with the `flagged_messages:read` scope. The token's user or service account must have the Admin role.

A Compliance Access Key needs the `read:compliance_review_items` scope. A key of a parent organization, or of an organization under one, can use `read:compliance_user_data` or `read:org_audit` instead.

A 404 means the message doesn't exist, isn't flagged or can't be read with your credential. Flagged messages may also return a 404 if they're outside your credential's organization or belong to your end customer's user profile or Workspace.

A 400 may include one of these codes in `error.details.error_code`:

- `cmek_key_disabled`, `storage_bucket_unreadable` or `customer_storage_refusal_unattributed` means access to your encryption key or storage bucket was refused.
- `api_key_not_restricted_to_organization` means your API key covers all organizations under a parent that has the Compliance API turned off. Create a new key in the organization where your current key was created, which has the Compliance API on. Choose "Only this organization" if you see that option.

## Path parameters

- `item_id: string`

  The ID of the item. For a message, its ID as the client received it or as a review case lists it, such as `msg_...`.

## Headers

- `"anthropic-version": optional string`

  The version of the Claude API you want to use.

  Read more about versioning and our version history [here](https://platform.claude.com/docs/en/api/versioning?sdk=http).

- `"anthropic-beta": optional array of AnthropicBeta`

  Optional header to specify the beta version(s) you want to use.

  - `string`

  - `"computer-use-2024-10-22"`

  - `"computer-use-2025-01-24"`

  - `"output-128k-2025-02-19"`

  - `"mcp-client-2025-04-04"`

  - `"mcp-client-2025-11-20"`

  - `"dev-full-thinking-2025-05-14"`

  - `"interleaved-thinking-2025-05-14"`

  - `"code-execution-2025-05-22"`

  - `"context-1m-2025-08-07"`

  - `"context-management-2025-06-27"`

  - `"model-context-window-exceeded-2025-08-26"`

  - `"fast-mode-2026-02-01"`

  - `"output-300k-2026-03-24"`

  - `"user-profiles-2026-03-24"`

  - `"user-profiles-2026-08-18"`

  - `"user-profiles-2026-09-04"`

  - `"advisor-tool-2026-03-01"`

  - `"managed-agents-2026-04-01"`

  - `"dreaming-2026-04-21"`

  - `"thinking-token-count-2026-05-13"`

  - `"server-side-fallback-2026-06-01"`

  - `"server-side-fallback-2026-07-01"`

  - `"fallback-credit-2026-06-01"`

  - `"fallback-credit-2026-07-01"`

  - `"agent-memory-2026-07-22"`

  - `"mid-conversation-tool-changes-2026-07-01"`

  - `"compact-2026-01-12"`

  - `"computer-use-2025-11-24"`

  - `"mcp-tunnels-2026-06-22"`

  - `"structured-outputs-2025-11-13"`

  - `"task-budgets-2026-03-13"`

  - `"thinking-display-updates-2026-08-18"`

  - `"mid-conversation-output-config-2026-07-01"`

  - `"thinking-binding-controls-2026-08-01"`

  - `"mid-conversation-system-clear-at-2026-08-21"`

  - `"compact-2026-09-04"`

  - `"inline-tools-2026-09-15"`

  - `"mcp-client-2026-09-15"`

  - `"ce-plugins-2026-09-01"`

  - `"spend-limit-reads-2026-09-26"`

  - `"telemetry-destinations-2026-08-11"`

  - `"webhooks-2026-10-07"`

  - `"admin-user-sign-out-2026-10-08"`

  - `"message-threads-2026-08-12"`

  - `"analytics-usage-cost-2026-08-24"`

  - `"experimental-claude-tag-2026-10-21"`

  - `"admin-ip-allowlist-2026-10-22"`

  - `"ce-claude-code-managed-settings-2026-10-06"`

  - `"ce-connectors-2026-09-16"`

  - `"ce-project-tags-2026-10-09"`

  - `"efs-2026-10-01"`

  - `"google-managed-data-controls-2026-09-01"`

  - `"mcp-client-2026-11-21"`

  - `"platform-efs-attestation-2026-11-05"`

  - `"resumption-2026-10-08"`

  - `"thinking-display-titles-2026-12-01"`

  - `"user-profiles-billing-2026-10-01"`

- `"anthropic-user-profile-id": optional string`

  The ID of the user profile that the message was recorded with (`uprof_...`). Send it for a message recorded with a user profile, and leave it out for a message recorded with none.

## Returns

- `BetaComplianceReviewItem object`

  One stored item that the organization it belongs to can read for review.

  - `type: "compliance_review_item"`

    The object type, always `compliance_review_item`.

  - `actor: BetaComplianceReviewActor or null`

    For a message, who it is attributed to. Null when no sender was recorded. New types can appear, so accept a type that you don't know.

    - `BetaComplianceReviewUserActor object`

      A user: the signed-in user who sent the message, the user that the sending API key is linked to, or the creator of a key in a Claude Code Workspace.

      - `type: "user_actor"`

      - `email_address: string or null`

        The user's email address. Set only for a current member of an organization that the API key can read.

      - `user_id: string`

        The ID of the user (`user_...`).

    - `BetaComplianceReviewAPIActor object`

      An API key, when the message is attributed to no user or service account.

      - `type: "api_actor"`

      - `api_key_id: string`

        The ID of the API key (`apikey_...`).

    - `BetaComplianceReviewServiceAccountActor object`

      A service account.

      - `type: "service_account_actor"`

      - `service_account_id: string`

        The ID of the service account (`svac_...`).

    - `BetaComplianceReviewFederatedActor object`

      The cloud identity that sent the message through Claude Models on Google Cloud (Anthropic managed) or Claude Platform on AWS.

      - `type: "federated_actor"`

      - `provider: BetaComplianceReviewFederatedActorProvider`

        The cloud account that the identity called from. New types can appear, so accept a type that you don't know.

        - `BetaComplianceReviewAWSProvider object`

          An AWS account.

          - `type: "aws"`

          - `account_id: string`

            The ID of the AWS account.

          - `signed_principal: string`

            The ARN of the caller's IAM principal, which AWS signed.

        - `BetaComplianceReviewGCPProvider object`

          A Google Cloud project.

          - `type: "gcp"`

          - `project_number: string`

            The number of the Google Cloud project.

      - `subject: string`

        The identity, as its cloud names it. On AWS, the ARN of the caller's session, or of its IAM principal when there is none. The last part of a role session's ARN is the session name, which the caller may have chosen. AWS signed `provider.signed_principal`.

  - `content_expires_at: string`

    Read the item, and save any copy you need, by this time. The item can stop being readable sooner.

    format: date-time

  - `created_at: string`

    For a message, when Anthropic received the call.

    format: date-time

  - `details: BetaComplianceReviewItemDetails`

    What is particular to this kind of item. New types can appear, so accept a type that you don't know.

    - `BetaComplianceReviewMessageDetails object`

      A message sent to Claude.

      - `type: "message"`

      - `content: BetaComplianceReviewMessageContent or null`

        The stored request and response. Null when `content_unavailable_reason` is set. New types can appear, so accept a type that you don't know.

        - `BetaComplianceReviewCreateMessageContent object`

          A request to create a message, and its response.

          - `type: "create_message"`

          - `request: map[unknown]`

            The `POST /v1/messages` request body, without thinking blocks or unpublished fields. For a user's message from an Anthropic app, such as Claude Code, `system` is a placeholder.

          - `response: BetaMessage or null`

            The model's `Message`, without thinking blocks or unpublished fields. Null when no response was stored, for example because the client disconnected.

            - `type: "message"`

              Object type.

              For Messages, this is always `"message"`.

              default: message

            - `id: string`

              Unique object identifier.

              The format and length of IDs may change over time.

            - `container: BetaContainer or null`

              Information about the container used in this request.

              This will be non-null if a container tool (e.g. code execution) was used.

              - `id: string`

                Identifier for the container used in this request

              - `expires_at: string`

                The time at which the container will expire.

                format: date-time

              - `skills: array of BetaContainerSkill or null`

                Skills loaded in the container

                - `type: "anthropic" or "custom"`

                  Type of skill - either 'anthropic' (built-in) or 'custom' (user-defined)

                  - `"anthropic"`

                  - `"custom"`

                - `skill_id: string`

                  Skill ID

                  minLength: 1, maxLength: 64

                - `version: string`

                  The resolved version: a skill version ID for custom skills.

                  minLength: 1, maxLength: 64

            - `content: array of BetaContentBlock`

              Content generated by the model.

              This is an array of content blocks, each of which has a `type` that determines its shape.

              Example:

              ```json
              [{"type": "text", "text": "Hi, I'm Claude."}]
              ```

              If the request input `messages` ended with an `assistant` turn, then the response `content` will continue directly from that last turn. You can use this to constrain the model's output.

              For example, if the input `messages` were:

              ```json
              [
                {"role": "user", "content": "What's the Greek name for Sun? (A) Sol (B) Helios (C) Sun"},
                {"role": "assistant", "content": "The best answer is ("}
              ]
              ```

              Then the response `content` might be:

              ```json
              [{"type": "text", "text": "B)"}]
              ```

              - `BetaTextBlock object`

                - `type: "text"`

                  default: text

                - `citations: array of BetaTextCitation or null`

                  Citations supporting the text block.

                  The type of citation returned will depend on the type of document being cited. Citing a PDF results in `page_location`, plain text results in `char_location`, and content document results in `content_block_location`.

                  - `BetaCitationCharLocation object`

                    - `type: "char_location"`

                      default: char_location

                    - `cited_text: string`

                    - `document_index: number`

                      minimum: 0

                    - `document_title: string or null`

                    - `end_char_index: number`

                    - `file_id: string or null`

                    - `start_char_index: number`

                      minimum: 0

                  - `BetaCitationPageLocation object`

                    - `type: "page_location"`

                      default: page_location

                    - `cited_text: string`

                    - `document_index: number`

                      minimum: 0

                    - `document_title: string or null`

                    - `end_page_number: number`

                    - `file_id: string or null`

                    - `start_page_number: number`

                      minimum: 1

                  - `BetaCitationContentBlockLocation object`

                    - `type: "content_block_location"`

                      default: content_block_location

                    - `cited_text: string`

                      The full text of the cited block range, concatenated.

                      Always equals the contents of `content[start_block_index:end_block_index]` joined together. The text block is the minimal citable unit; this field is never a substring of a single block. Not counted toward output tokens, and not counted toward input tokens when sent back in subsequent turns.

                    - `document_index: number`

                      minimum: 0

                    - `document_title: string or null`

                    - `end_block_index: number`

                      Exclusive 0-based end index of the cited block range in the source's `content` array.

                      Always greater than `start_block_index`; a single-block citation has `end_block_index = start_block_index + 1`.

                    - `file_id: string or null`

                    - `start_block_index: number`

                      0-based index of the first cited block in the source's `content` array.

                      minimum: 0

                  - `BetaCitationsWebSearchResultLocation object`

                    - `type: "web_search_result_location"`

                      default: web_search_result_location

                    - `cited_text: string`

                    - `encrypted_index: string`

                    - `title: string or null`

                      maxLength: 512

                    - `url: string`

                  - `BetaCitationSearchResultLocation object`

                    - `type: "search_result_location"`

                      default: search_result_location

                    - `cited_text: string`

                      The full text of the cited block range, concatenated.

                      Always equals the contents of `content[start_block_index:end_block_index]` joined together. The text block is the minimal citable unit; this field is never a substring of a single block. Not counted toward output tokens, and not counted toward input tokens when sent back in subsequent turns.

                    - `end_block_index: number`

                      Exclusive 0-based end index of the cited block range in the source's `content` array.

                      Always greater than `start_block_index`; a single-block citation has `end_block_index = start_block_index + 1`.

                    - `search_result_index: number`

                      0-based index of the cited search result among all `search_result` content blocks in the request, in the order they appear across messages and tool results.

                      Counted separately from `document_index`; server-side web search results are not included in this count.

                      minimum: 0

                    - `source: string`

                    - `start_block_index: number`

                      0-based index of the first cited block in the source's `content` array.

                      minimum: 0

                    - `title: string or null`

                - `text: string`

              - `BetaThinkingBlock object`

                - `type: "thinking"`

                  default: thinking

                - `signature: string`

                  A value used to verify that this thinking block was generated by Claude when it is passed back to the API.

                  This is an opaque field and should not be interpreted or parsed. When passing thinking blocks back to the API (required when using tools with extended thinking), pass them back exactly as received, with this field intact.

                  See [extended thinking](https://platform.claude.com/docs/en/build-with-claude/extended-thinking?sdk=http) for details.

                - `thinking: string`

                  The text of Claude's thinking process for this block.

              - `BetaRedactedThinkingBlock object`

                - `type: "redacted_thinking"`

                  default: redacted_thinking

                - `data: string`

                  The contents of this redacted thinking block, returned when portions of the model's thinking were safety-redacted. This field is opaque and encrypted, with no readable content.

                  Pass `redacted_thinking` blocks back to the API unchanged when continuing a multi-turn conversation.

                  See [extended thinking](https://platform.claude.com/docs/en/build-with-claude/extended-thinking?sdk=http#redacted-thinking-blocks) for details.

              - `BetaToolUseBlock object`

                - `type: "tool_use"`

                  default: tool_use

                - `id: string`

                  pattern: ^[a-zA-Z0-9_-]+$

                - `input: map[unknown]`

                - `name: string`

                  minLength: 1

                - `caller: optional BetaDirectCaller or BetaServerToolCaller or BetaServerToolCaller20260120`

                  - `BetaDirectCaller object`

                    Tool invocation directly from the model.

                    - `type: "direct"`

                  - `BetaServerToolCaller object`

                    Tool invocation generated by a server-side tool.

                    - `type: "code_execution_20250825"`

                    - `tool_id: string`

                      pattern: ^srvtoolu_[a-zA-Z0-9_]+$

                  - `BetaServerToolCaller20260120 object`

                    - `type: "code_execution_20260120"`

                    - `tool_id: string`

                      pattern: ^srvtoolu_[a-zA-Z0-9_]+$

                - `toolset_name: optional string or null`

                  For a toolset member tool_use, the toolset family.

                  minLength: 1, maxLength: 64, pattern: ^[a-zA-Z0-9_-]+$

              - `BetaServerToolUseBlock object`

                - `type: "server_tool_use"`

                  default: server_tool_use

                - `id: string`

                  pattern: ^srvtoolu_[a-zA-Z0-9_]+$

                - `input: map[unknown]`

                - `name: "advisor" or "web_search" or "web_fetch" or 5 more`

                  - `"advisor"`

                  - `"web_search"`

                  - `"web_fetch"`

                  - `"code_execution"`

                  - `"bash_code_execution"`

                  - `"text_editor_code_execution"`

                  - `"tool_search_tool_regex"`

                  - `"tool_search_tool_bm25"`

                - `caller: optional BetaDirectCaller or BetaServerToolCaller or BetaServerToolCaller20260120`

                  - `BetaDirectCaller object`

                    Tool invocation directly from the model.

                  - `BetaServerToolCaller object`

                    Tool invocation generated by a server-side tool.

                  - `BetaServerToolCaller20260120 object`

              - `BetaWebSearchToolResultBlock object`

                - `type: "web_search_tool_result"`

                  default: web_search_tool_result

                - `content: BetaWebSearchToolResultBlockContent`

                  - `BetaWebSearchToolResultErrorObject object`

                    - `type: "web_search_tool_result_error"`

                      default: web_search_tool_result_error

                    - `error_code: BetaWebSearchToolResultErrorCode`

                      - `"invalid_tool_input"`

                      - `"unavailable"`

                      - `"max_uses_exceeded"`

                      - `"too_many_requests"`

                      - `"query_too_long"`

                      - `"request_too_large"`

                  - `array of BetaWebSearchResultBlock`

                    - `type: "web_search_result"`

                      default: web_search_result

                    - `encrypted_content: string`

                    - `page_age: string or null`

                    - `title: string`

                    - `url: string`

                - `tool_use_id: string`

                  pattern: ^srvtoolu_[a-zA-Z0-9_]+$

                - `caller: optional BetaDirectCaller or BetaServerToolCaller or BetaServerToolCaller20260120`

                  - `BetaDirectCaller object`

                    Tool invocation directly from the model.

                  - `BetaServerToolCaller object`

                    Tool invocation generated by a server-side tool.

                  - `BetaServerToolCaller20260120 object`

              - `BetaWebFetchToolResultBlock object`

                - `type: "web_fetch_tool_result"`

                  default: web_fetch_tool_result

                - `content: BetaWebFetchToolResultErrorBlock or BetaWebFetchBlock`

                  - `BetaWebFetchToolResultErrorBlock object`

                    - `type: "web_fetch_tool_result_error"`

                      default: web_fetch_tool_result_error

                    - `error_code: BetaWebFetchToolResultErrorCode`

                      - `"invalid_tool_input"`

                      - `"url_too_long"`

                      - `"url_not_allowed"`

                      - `"url_not_in_prior_context"`

                      - `"url_not_accessible"`

                      - `"unsupported_content_type"`

                      - `"too_many_requests"`

                      - `"max_uses_exceeded"`

                      - `"unavailable"`

                      - `"content_too_large"`

                  - `BetaWebFetchBlock object`

                    - `type: "web_fetch_result"`

                      default: web_fetch_result

                    - `content: BetaDocumentBlock`

                      - `type: "document"`

                        default: document

                      - `citations: BetaCitationConfig or null`

                        Citation configuration for the document

                        - `enabled: boolean`

                          default: false

                      - `source: BetaBase64PDFSource or BetaPlainTextSource`

                        - `BetaBase64PDFSource object`

                          - `type: "base64"`

                          - `data: string`

                            format: byte

                          - `media_type: "application/pdf"`

                        - `BetaPlainTextSource object`

                          - `type: "text"`

                          - `data: string`

                          - `media_type: "text/plain"`

                      - `title: string or null`

                        The title of the document

                    - `retrieved_at: string or null`

                      ISO 8601 timestamp when the content was retrieved

                    - `url: string`

                      Fetched content URL

                - `tool_use_id: string`

                  pattern: ^srvtoolu_[a-zA-Z0-9_]+$

                - `caller: optional BetaDirectCaller or BetaServerToolCaller or BetaServerToolCaller20260120`

                  - `BetaDirectCaller object`

                    Tool invocation directly from the model.

                  - `BetaServerToolCaller object`

                    Tool invocation generated by a server-side tool.

                  - `BetaServerToolCaller20260120 object`

              - `BetaAdvisorToolResultBlock object`

                - `type: "advisor_tool_result"`

                  default: advisor_tool_result

                - `content: BetaAdvisorToolResultErrorObject or BetaAdvisorResultBlock or BetaAdvisorRedactedResultBlock`

                  - `BetaAdvisorToolResultErrorObject object`

                    - `type: "advisor_tool_result_error"`

                      default: advisor_tool_result_error

                    - `error_code: "max_uses_exceeded" or "prompt_too_long" or "too_many_requests" or 4 more`

                      - `"max_uses_exceeded"`

                      - `"prompt_too_long"`

                      - `"too_many_requests"`

                      - `"overloaded"`

                      - `"unavailable"`

                      - `"execution_time_exceeded"`

                      - `"model_not_found"`

                  - `BetaAdvisorResultBlock object`

                    - `type: "advisor_result"`

                      default: advisor_result

                    - `stop_reason: string or null`

                      The advisor sub-inference's stop reason (same values as the top-level message `stop_reason`). `max_tokens` indicates the advisor's output was truncated at the tool's `max_tokens` value or the advisor model's policy cap.

                    - `text: string`

                  - `BetaAdvisorRedactedResultBlock object`

                    - `type: "advisor_redacted_result"`

                      default: advisor_redacted_result

                    - `encrypted_content: string`

                      Opaque blob containing the advisor's output. Round-trip verbatim; do not inspect or modify.

                    - `stop_reason: string or null`

                      The advisor sub-inference's stop reason (same values as the top-level message `stop_reason`).

                - `tool_use_id: string`

                  pattern: ^srvtoolu_[a-zA-Z0-9_]+$

              - `BetaCodeExecutionToolResultBlock object`

                - `type: "code_execution_tool_result"`

                  default: code_execution_tool_result

                - `content: BetaCodeExecutionToolResultBlockContent`

                  - `BetaCodeExecutionToolResultErrorObject object`

                    - `type: "code_execution_tool_result_error"`

                      default: code_execution_tool_result_error

                    - `error_code: BetaCodeExecutionToolResultErrorCode`

                      - `"invalid_tool_input"`

                      - `"unavailable"`

                      - `"too_many_requests"`

                      - `"execution_time_exceeded"`

                  - `BetaCodeExecutionResultBlock object`

                    - `type: "code_execution_result"`

                      default: code_execution_result

                    - `content: array of BetaCodeExecutionOutputBlock`

                      - `type: "code_execution_output"`

                        default: code_execution_output

                      - `file_id: string`

                    - `return_code: number`

                    - `stderr: string`

                    - `stdout: string`

                  - `BetaEncryptedCodeExecutionResultBlock object`

                    The output and exit code of Python code that Claude ran with the code execution tool, with standard output in encrypted form.

                    The API returns this block in place of `code_execution_result` when the code called the web search tool.

                    See the [programmatic tool calling guide](https://platform.claude.com/docs/en/agents-and-tools/tool-use/programmatic-tool-calling?sdk=http) to learn more about programmatic tool calling.

                    - `type: "encrypted_code_execution_result"`

                      default: encrypted_code_execution_result

                    - `content: array of BetaCodeExecutionOutputBlock`

                      - `type: "code_execution_output"`

                        default: code_execution_output

                      - `file_id: string`

                    - `encrypted_stdout: string`

                    - `return_code: number`

                    - `stderr: string`

                - `tool_use_id: string`

                  pattern: ^srvtoolu_[a-zA-Z0-9_]+$

              - `BetaBashCodeExecutionToolResultBlock object`

                - `type: "bash_code_execution_tool_result"`

                  default: bash_code_execution_tool_result

                - `content: BetaBashCodeExecutionToolResultErrorObject or BetaBashCodeExecutionResultBlock`

                  - `BetaBashCodeExecutionToolResultErrorObject object`

                    - `type: "bash_code_execution_tool_result_error"`

                      default: bash_code_execution_tool_result_error

                    - `error_code: "invalid_tool_input" or "unavailable" or "too_many_requests" or 2 more`

                      - `"invalid_tool_input"`

                      - `"unavailable"`

                      - `"too_many_requests"`

                      - `"execution_time_exceeded"`

                      - `"output_file_too_large"`

                  - `BetaBashCodeExecutionResultBlock object`

                    - `type: "bash_code_execution_result"`

                      default: bash_code_execution_result

                    - `content: array of BetaBashCodeExecutionOutputBlock`

                      - `type: "bash_code_execution_output"`

                        default: bash_code_execution_output

                      - `file_id: string`

                    - `return_code: number`

                    - `stderr: string`

                    - `stdout: string`

                - `tool_use_id: string`

                  pattern: ^srvtoolu_[a-zA-Z0-9_]+$

              - `BetaTextEditorCodeExecutionToolResultBlock object`

                - `type: "text_editor_code_execution_tool_result"`

                  default: text_editor_code_execution_tool_result

                - `content: BetaTextEditorCodeExecutionToolResultErrorObject or BetaTextEditorCodeExecutionViewResultBlock or BetaTextEditorCodeExecutionCreateResultBlock or BetaTextEditorCodeExecutionStrReplaceResultBlock`

                  - `BetaTextEditorCodeExecutionToolResultErrorObject object`

                    - `type: "text_editor_code_execution_tool_result_error"`

                      default: text_editor_code_execution_tool_result_error

                    - `error_code: "invalid_tool_input" or "unavailable" or "too_many_requests" or 2 more`

                      - `"invalid_tool_input"`

                      - `"unavailable"`

                      - `"too_many_requests"`

                      - `"execution_time_exceeded"`

                      - `"file_not_found"`

                    - `error_message: string or null`

                  - `BetaTextEditorCodeExecutionViewResultBlock object`

                    - `type: "text_editor_code_execution_view_result"`

                      default: text_editor_code_execution_view_result

                    - `content: string`

                    - `file_type: "text" or "image" or "pdf"`

                      - `"text"`

                      - `"image"`

                      - `"pdf"`

                    - `num_lines: number or null`

                    - `start_line: number or null`

                    - `total_lines: number or null`

                  - `BetaTextEditorCodeExecutionCreateResultBlock object`

                    - `type: "text_editor_code_execution_create_result"`

                      default: text_editor_code_execution_create_result

                    - `is_file_update: boolean`

                  - `BetaTextEditorCodeExecutionStrReplaceResultBlock object`

                    - `type: "text_editor_code_execution_str_replace_result"`

                      default: text_editor_code_execution_str_replace_result

                    - `lines: array of string or null`

                    - `new_lines: number or null`

                    - `new_start: number or null`

                    - `old_lines: number or null`

                    - `old_start: number or null`

                - `tool_use_id: string`

                  pattern: ^srvtoolu_[a-zA-Z0-9_]+$

              - `BetaToolSearchToolResultBlock object`

                - `type: "tool_search_tool_result"`

                  default: tool_search_tool_result

                - `content: BetaToolSearchToolResultErrorObject or BetaToolSearchToolSearchResultBlock`

                  - `BetaToolSearchToolResultErrorObject object`

                    - `type: "tool_search_tool_result_error"`

                      default: tool_search_tool_result_error

                    - `error_code: "invalid_tool_input" or "unavailable" or "too_many_requests" or "execution_time_exceeded"`

                      - `"invalid_tool_input"`

                      - `"unavailable"`

                      - `"too_many_requests"`

                      - `"execution_time_exceeded"`

                    - `error_message: string or null`

                  - `BetaToolSearchToolSearchResultBlock object`

                    - `type: "tool_search_tool_search_result"`

                      default: tool_search_tool_search_result

                    - `tool_references: array of BetaToolReferenceBlock`

                      - `type: "tool_reference"`

                        default: tool_reference

                      - `tool_name: string`

                        minLength: 1, maxLength: 256, pattern: ^[a-zA-Z0-9_-]{1,256}$

                - `tool_use_id: string`

                  pattern: ^srvtoolu_[a-zA-Z0-9_]+$

              - `BetaMCPToolUseBlock object`

                - `type: "mcp_tool_use"`

                  default: mcp_tool_use

                - `id: string`

                  pattern: ^[a-zA-Z0-9_-]+$

                - `input: map[unknown]`

                - `name: string`

                  The name of the MCP tool

                - `server_name: string`

                  The name of the MCP server

              - `BetaMCPToolResultBlock object`

                - `type: "mcp_tool_result"`

                  default: mcp_tool_result

                - `content: string or array of BetaMCPToolResultContent`

                  - `string`

                  - `BetaMCPToolResultBlockContent = array of BetaMCPToolResultContent`

                    - `BetaTextBlock object`

                    - `BetaMCPToolResultImageBlock object`

                      An image that an MCP tool returned. A `text` block takes the place of an image that is left out.

                      - `type: "image"`

                        default: image

                      - `source: BetaBase64ImageSource`

                        The image's media type and base64 data.

                        - `BetaBase64ImageSource object`

                          - `type: "base64"`

                          - `data: string`

                            format: byte

                          - `media_type: "image/jpeg" or "image/png" or "image/gif" or "image/webp"`

                            - `"image/jpeg"`

                            - `"image/png"`

                            - `"image/gif"`

                            - `"image/webp"`

                - `is_error: boolean`

                  default: false

                - `tool_use_id: string`

                  pattern: ^[a-zA-Z0-9_-]+$

              - `BetaContainerUploadBlock object`

                Response model for a file uploaded to the container.

                - `type: "container_upload"`

                  default: container_upload

                - `file_id: string`

              - `BetaCompactionBlock object`

                A summary that stands in for the messages it summarizes.

                A block that carries a `signature` (the compact-2026-09-04 beta) never has
                null content. A block without a `signature` has null content when no
                summary was produced. A block with null content can be sent back as
                returned, and the server ignores it.

                - `type: "compaction"`

                  default: compaction

                - `content: string or null`

                  The summary text, or null when no summary was produced. Never null on a block that carries a `signature`.

                - `encrypted_content: string or null`

                  Opaque metadata from prior compaction, to be round-tripped verbatim

                - `signature: optional string or null`

                  Signature over the summary, to be sent back with the block verbatim

                - `tool_changes: optional array of BetaResponseToolAdditionBlock or BetaResponseToolRemovalBlock or null`

                  Under compact-2026-09-04, the `tool_addition` and `tool_removal` blocks that take the request's `tools` to the tool set in effect when the summarized messages end. Absent, never `[]`, when those messages held no tool block or the server did not record the changes. The request's `tools` then apply after the summary, and a caller that still needs the changes sends them itself in a `role: "system"` message after the block. Send the block back unchanged. `null` and `[]` sent back mean absent.

                  - `BetaResponseToolAdditionBlock object`

                    An entry of a `compaction` block's `tool_changes`: a tool the
                    compacted range made available, as a reference to a `tools` entry or
                    MCP toolset, or as the tool definition in effect at the end of the
                    range, by value. Send it back unchanged.

                    - `type: "tool_addition"`

                      default: tool_addition

                    - `tool: BetaResponseToolChangeToolReference or BetaResponseToolChangeMCPToolReference or BetaResponseToolChangeMCPToolsetReference or BetaToolChangeToolDefinition`

                      The tool made available: a reference to a `tools` entry or MCP toolset, or a `tool_definition` carrying the definition by value.

                      - `BetaResponseToolChangeToolReference object`

                        Reference to a single tool, by the name the model uses to call it, as
                        a `compaction` block's `tool_changes` entry reports it: a tool
                        declared in `tools` or defined by an earlier `tool_addition` block.
                        Send it back unchanged with the block.

                        - `type: "tool_reference"`

                          default: tool_reference

                        - `name: string`

                      - `BetaResponseToolChangeMCPToolReference object`

                        Reference to a single MCP tool, by its server and its name on that
                        server, as a `compaction` block's `tool_changes` entry reports it.
                        Send it back unchanged with the block.

                        - `type: "mcp_tool_reference"`

                          default: mcp_tool_reference

                        - `name: string`

                        - `server_name: string`

                      - `BetaResponseToolChangeMCPToolsetReference object`

                        Reference to every tool in the named MCP server's toolset, as a
                        `compaction` block's `tool_changes` entry reports it. Send it back
                        unchanged with the block.

                        - `type: "mcp_toolset_reference"`

                          default: mcp_toolset_reference

                        - `server_name: string`

                      - `BetaToolChangeToolDefinition object`

                        A tool defined by value, as a `compaction` block's `tool_changes` entry
                        reports it: `definition` is the tool's definition as it was sent, in the
                        form of a `tools` entry, without `cache_control`. Send it back unchanged
                        with the block.

                        - `type: "tool_definition"`

                          default: tool_definition

                        - `definition: BetaResponseToolUnion`

                          - `BetaResponseTool object`

                            A custom tool definition, as sent.

                            - `type: optional "custom" or null`

                            - `input_schema: BetaResponseToolInputSchema`

                              [JSON schema](https://json-schema.org/draft/2020-12) for this tool's input.

                              This defines the shape of the `input` that your tool accepts and that the model will produce.

                              - `type: "object"`

                              - `properties: optional map[unknown] or null`

                              - `required: optional array of string or null`

                            - `name: string`

                              Name of the tool.

                              This is how the tool will be called by the model and in `tool_use` blocks.

                              minLength: 1, maxLength: 128, pattern: ^[a-zA-Z0-9_-]{1,128}$

                            - `allowed_callers: optional array of "direct" or "code_execution_20250825" or "code_execution_20260120" or "code_execution_20260521"`

                              - `"direct"`

                              - `"code_execution_20250825"`

                              - `"code_execution_20260120"`

                              - `"code_execution_20260521"`

                            - `defer_loading: optional boolean`

                              If true, tool will not be included in initial system prompt. Only loaded when returned via tool_reference from tool search.

                            - `description: optional string`

                              Description of what this tool does.

                              Tool descriptions should be as detailed as possible. The more information that the model has about what the tool is and how to use it, the better it will perform. You can use natural language descriptions to reinforce important aspects of the tool input JSON schema.

                            - `eager_input_streaming: optional boolean or null`

                              Enable eager input streaming for this tool. When true, tool input parameters will be streamed incrementally as they are generated, and types will be inferred on-the-fly rather than buffering the full JSON output. When false, streaming is disabled for this tool even if the fine-grained-tool-streaming beta is active. When null (default), uses the default behavior based on beta headers.

                            - `input_examples: optional array of map[unknown]`

                            - `strict: optional boolean`

                              When true, guarantees schema validation on tool names and inputs

                          - `BetaToolBash20241022 object`

                            - `type: "bash_20241022"`

                            - `name: "bash"`

                              Name of the tool.

                              This is how the tool will be called by the model and in `tool_use` blocks.

                            - `allowed_callers: optional array of "direct" or "code_execution_20250825" or "code_execution_20260120" or "code_execution_20260521"`

                              - `"direct"`

                              - `"code_execution_20250825"`

                              - `"code_execution_20260120"`

                              - `"code_execution_20260521"`

                            - `cache_control: optional BetaCacheControlEphemeral or null`

                              Create a cache control breakpoint at this content block.

                              - `type: "ephemeral"`

                              - `ttl: optional "5m" or "1h"`

                                The time-to-live for the cache control breakpoint.

                                This may be one the following values:

                                - `5m`: 5 minutes
                                - `1h`: 1 hour

                                Defaults to `5m`. See [prompt caching pricing](https://platform.claude.com/docs/en/build-with-claude/prompt-caching?sdk=http) for details.

                                - `"5m"`

                                - `"1h"`

                            - `defer_loading: optional boolean`

                              If true, tool will not be included in initial system prompt. Only loaded when returned via tool_reference from tool search.

                            - `input_examples: optional array of map[unknown]`

                            - `strict: optional boolean`

                              When true, guarantees schema validation on tool names and inputs

                          - `BetaToolBash20250124 object`

                            - `type: "bash_20250124"`

                            - `name: "bash"`

                              Name of the tool.

                              This is how the tool will be called by the model and in `tool_use` blocks.

                            - `allowed_callers: optional array of "direct" or "code_execution_20250825" or "code_execution_20260120" or "code_execution_20260521"`

                              - `"direct"`

                              - `"code_execution_20250825"`

                              - `"code_execution_20260120"`

                              - `"code_execution_20260521"`

                            - `cache_control: optional BetaCacheControlEphemeral or null`

                              Create a cache control breakpoint at this content block.

                            - `defer_loading: optional boolean`

                              If true, tool will not be included in initial system prompt. Only loaded when returned via tool_reference from tool search.

                            - `input_examples: optional array of map[unknown]`

                            - `strict: optional boolean`

                              When true, guarantees schema validation on tool names and inputs

                          - `BetaCodeExecutionTool20250522 object`

                            - `type: "code_execution_20250522"`

                            - `name: "code_execution"`

                              Name of the tool.

                              This is how the tool will be called by the model and in `tool_use` blocks.

                            - `allowed_callers: optional array of "direct" or "code_execution_20250825" or "code_execution_20260120" or "code_execution_20260521"`

                              - `"direct"`

                              - `"code_execution_20250825"`

                              - `"code_execution_20260120"`

                              - `"code_execution_20260521"`

                            - `cache_control: optional BetaCacheControlEphemeral or null`

                              Create a cache control breakpoint at this content block.

                            - `defer_loading: optional boolean`

                              If true, tool will not be included in initial system prompt. Only loaded when returned via tool_reference from tool search.

                            - `strict: optional boolean`

                              When true, guarantees schema validation on tool names and inputs

                          - `BetaCodeExecutionTool20250825 object`

                            - `type: "code_execution_20250825"`

                            - `name: "code_execution"`

                              Name of the tool.

                              This is how the tool will be called by the model and in `tool_use` blocks.

                            - `allowed_callers: optional array of "direct" or "code_execution_20250825" or "code_execution_20260120" or "code_execution_20260521"`

                              - `"direct"`

                              - `"code_execution_20250825"`

                              - `"code_execution_20260120"`

                              - `"code_execution_20260521"`

                            - `cache_control: optional BetaCacheControlEphemeral or null`

                              Create a cache control breakpoint at this content block.

                            - `defer_loading: optional boolean`

                              If true, tool will not be included in initial system prompt. Only loaded when returned via tool_reference from tool search.

                            - `strict: optional boolean`

                              When true, guarantees schema validation on tool names and inputs

                          - `BetaCodeExecutionTool20260120 object`

                            A `tools` entry for the code execution tool, version `code_execution_20260120`. It adds REPL state persistence to version `code_execution_20250825`.

                            REPL state persistence applies with programmatic tool calling. With it, the Python interpreter state, such as variable bindings, persists across requests that reuse the container.

                            See the [code execution tool guide](https://platform.claude.com/docs/en/agents-and-tools/tool-use/code-execution-tool?sdk=http#tool-versions) to learn what each tool version adds.

                            - `type: "code_execution_20260120"`

                            - `name: "code_execution"`

                              Name of the tool.

                              This is how the tool will be called by the model and in `tool_use` blocks.

                            - `allowed_callers: optional array of "direct" or "code_execution_20250825" or "code_execution_20260120" or "code_execution_20260521"`

                              - `"direct"`

                              - `"code_execution_20250825"`

                              - `"code_execution_20260120"`

                              - `"code_execution_20260521"`

                            - `cache_control: optional BetaCacheControlEphemeral or null`

                              Create a cache control breakpoint at this content block.

                            - `defer_loading: optional boolean`

                              If true, tool will not be included in initial system prompt. Only loaded when returned via tool_reference from tool search.

                            - `strict: optional boolean`

                              When true, guarantees schema validation on tool names and inputs

                          - `BetaCodeExecutionTool20260521 object`

                            Code execution tool with REPL state persistence.

                            - `type: "code_execution_20260521"`

                            - `name: "code_execution"`

                              Name of the tool.

                              This is how the tool will be called by the model and in `tool_use` blocks.

                            - `allowed_callers: optional array of "direct" or "code_execution_20250825" or "code_execution_20260120" or "code_execution_20260521"`

                              - `"direct"`

                              - `"code_execution_20250825"`

                              - `"code_execution_20260120"`

                              - `"code_execution_20260521"`

                            - `cache_control: optional BetaCacheControlEphemeral or null`

                              Create a cache control breakpoint at this content block.

                            - `defer_loading: optional boolean`

                              If true, tool will not be included in initial system prompt. Only loaded when returned via tool_reference from tool search.

                            - `strict: optional boolean`

                              When true, guarantees schema validation on tool names and inputs

                          - `BetaBrowserToolset20260801 object`

                            The browser toolset: a single `tools[]` entry (carrying no
                            `name`) that declares the browser tool family. The model is served
                            the family's tool with any members disabled via `configs` removed
                            from its schema.

                            - `type: "browser_toolset_20260801"`

                            - `cache_control: optional BetaCacheControlEphemeral or null`

                              Create a cache control breakpoint at this content block.

                            - `configs: optional BetaBrowserToolsetConfigs or null`

                              Sparse per-member overrides, keyed by member name. Absent, null, and {} are equivalent; a member's defaults apply wherever its key is absent.

                              - `type: optional BetaBrowserTypeConfig or null`

                                `type`'s config overrides.

                                - `defer_loading: optional boolean or null`

                                  Defer loading for this member. Must resolve to the same value on every enabled member of the toolset.

                                - `enabled: optional boolean or null`

                                  Whether this member is offered to the model. Default is per member, per the toolset's documentation. A member whose enabled resolves false is withheld from the served schema.

                              - `close_tab: optional BetaBrowserCloseTabConfig or null`

                                `close_tab`'s config overrides.

                                - `defer_loading: optional boolean or null`

                                  Defer loading for this member. Must resolve to the same value on every enabled member of the toolset.

                                - `enabled: optional boolean or null`

                                  Whether this member is offered to the model. Default is per member, per the toolset's documentation. A member whose enabled resolves false is withheld from the served schema.

                              - `double_click: optional BetaBrowserDoubleClickConfig or null`

                                `double_click`'s config overrides.

                                - `defer_loading: optional boolean or null`

                                  Defer loading for this member. Must resolve to the same value on every enabled member of the toolset.

                                - `enabled: optional boolean or null`

                                  Whether this member is offered to the model. Default is per member, per the toolset's documentation. A member whose enabled resolves false is withheld from the served schema.

                              - `file_upload: optional BetaBrowserFileUploadConfig or null`

                                `file_upload`'s config overrides.

                                - `defer_loading: optional boolean or null`

                                  Defer loading for this member. Must resolve to the same value on every enabled member of the toolset.

                                - `enabled: optional boolean or null`

                                  Whether this member is offered to the model. Default is per member, per the toolset's documentation. A member whose enabled resolves false is withheld from the served schema.

                              - `find: optional BetaBrowserFindConfig or null`

                                `find`'s config overrides.

                                - `defer_loading: optional boolean or null`

                                  Defer loading for this member. Must resolve to the same value on every enabled member of the toolset.

                                - `enabled: optional boolean or null`

                                  Whether this member is offered to the model. Default is per member, per the toolset's documentation. A member whose enabled resolves false is withheld from the served schema.

                              - `form_input: optional BetaBrowserFormInputConfig or null`

                                `form_input`'s config overrides.

                                - `defer_loading: optional boolean or null`

                                  Defer loading for this member. Must resolve to the same value on every enabled member of the toolset.

                                - `enabled: optional boolean or null`

                                  Whether this member is offered to the model. Default is per member, per the toolset's documentation. A member whose enabled resolves false is withheld from the served schema.

                              - `get_page_text: optional BetaBrowserGetPageTextConfig or null`

                                `get_page_text`'s config overrides.

                                - `defer_loading: optional boolean or null`

                                  Defer loading for this member. Must resolve to the same value on every enabled member of the toolset.

                                - `enabled: optional boolean or null`

                                  Whether this member is offered to the model. Default is per member, per the toolset's documentation. A member whose enabled resolves false is withheld from the served schema.

                              - `hold_key: optional BetaBrowserHoldKeyConfig or null`

                                `hold_key`'s config overrides.

                                - `defer_loading: optional boolean or null`

                                  Defer loading for this member. Must resolve to the same value on every enabled member of the toolset.

                                - `enabled: optional boolean or null`

                                  Whether this member is offered to the model. Default is per member, per the toolset's documentation. A member whose enabled resolves false is withheld from the served schema.

                              - `hover: optional BetaBrowserHoverConfig or null`

                                `hover`'s config overrides.

                                - `defer_loading: optional boolean or null`

                                  Defer loading for this member. Must resolve to the same value on every enabled member of the toolset.

                                - `enabled: optional boolean or null`

                                  Whether this member is offered to the model. Default is per member, per the toolset's documentation. A member whose enabled resolves false is withheld from the served schema.

                              - `javascript_exec: optional BetaBrowserJavaScriptExecConfig or null`

                                `javascript_exec`'s config overrides.

                                - `defer_loading: optional boolean or null`

                                  Defer loading for this member. Must resolve to the same value on every enabled member of the toolset.

                                - `enabled: optional boolean or null`

                                  Whether this member is offered to the model. Default is per member, per the toolset's documentation. A member whose enabled resolves false is withheld from the served schema.

                              - `key: optional BetaBrowserKeyConfig or null`

                                `key`'s config overrides.

                                - `defer_loading: optional boolean or null`

                                  Defer loading for this member. Must resolve to the same value on every enabled member of the toolset.

                                - `enabled: optional boolean or null`

                                  Whether this member is offered to the model. Default is per member, per the toolset's documentation. A member whose enabled resolves false is withheld from the served schema.

                              - `left_click: optional BetaBrowserLeftClickConfig or null`

                                `left_click`'s config overrides.

                                - `defer_loading: optional boolean or null`

                                  Defer loading for this member. Must resolve to the same value on every enabled member of the toolset.

                                - `enabled: optional boolean or null`

                                  Whether this member is offered to the model. Default is per member, per the toolset's documentation. A member whose enabled resolves false is withheld from the served schema.

                              - `left_click_drag: optional BetaBrowserLeftClickDragConfig or null`

                                `left_click_drag`'s config overrides.

                                - `defer_loading: optional boolean or null`

                                  Defer loading for this member. Must resolve to the same value on every enabled member of the toolset.

                                - `enabled: optional boolean or null`

                                  Whether this member is offered to the model. Default is per member, per the toolset's documentation. A member whose enabled resolves false is withheld from the served schema.

                              - `left_mouse_down: optional BetaBrowserLeftMouseDownConfig or null`

                                `left_mouse_down`'s config overrides.

                                - `defer_loading: optional boolean or null`

                                  Defer loading for this member. Must resolve to the same value on every enabled member of the toolset.

                                - `enabled: optional boolean or null`

                                  Whether this member is offered to the model. Default is per member, per the toolset's documentation. A member whose enabled resolves false is withheld from the served schema.

                              - `left_mouse_up: optional BetaBrowserLeftMouseUpConfig or null`

                                `left_mouse_up`'s config overrides.

                                - `defer_loading: optional boolean or null`

                                  Defer loading for this member. Must resolve to the same value on every enabled member of the toolset.

                                - `enabled: optional boolean or null`

                                  Whether this member is offered to the model. Default is per member, per the toolset's documentation. A member whose enabled resolves false is withheld from the served schema.

                              - `list_tabs: optional BetaBrowserListTabsConfig or null`

                                `list_tabs`'s config overrides.

                                - `defer_loading: optional boolean or null`

                                  Defer loading for this member. Must resolve to the same value on every enabled member of the toolset.

                                - `enabled: optional boolean or null`

                                  Whether this member is offered to the model. Default is per member, per the toolset's documentation. A member whose enabled resolves false is withheld from the served schema.

                              - `middle_click: optional BetaBrowserMiddleClickConfig or null`

                                `middle_click`'s config overrides.

                                - `defer_loading: optional boolean or null`

                                  Defer loading for this member. Must resolve to the same value on every enabled member of the toolset.

                                - `enabled: optional boolean or null`

                                  Whether this member is offered to the model. Default is per member, per the toolset's documentation. A member whose enabled resolves false is withheld from the served schema.

                              - `mouse_move: optional BetaBrowserMouseMoveConfig or null`

                                `mouse_move`'s config overrides.

                                - `defer_loading: optional boolean or null`

                                  Defer loading for this member. Must resolve to the same value on every enabled member of the toolset.

                                - `enabled: optional boolean or null`

                                  Whether this member is offered to the model. Default is per member, per the toolset's documentation. A member whose enabled resolves false is withheld from the served schema.

                              - `navigate: optional BetaBrowserNavigateConfig or null`

                                `navigate`'s config overrides.

                                - `defer_loading: optional boolean or null`

                                  Defer loading for this member. Must resolve to the same value on every enabled member of the toolset.

                                - `enabled: optional boolean or null`

                                  Whether this member is offered to the model. Default is per member, per the toolset's documentation. A member whose enabled resolves false is withheld from the served schema.

                              - `new_tab: optional BetaBrowserNewTabConfig or null`

                                `new_tab`'s config overrides.

                                - `defer_loading: optional boolean or null`

                                  Defer loading for this member. Must resolve to the same value on every enabled member of the toolset.

                                - `enabled: optional boolean or null`

                                  Whether this member is offered to the model. Default is per member, per the toolset's documentation. A member whose enabled resolves false is withheld from the served schema.

                              - `read_console: optional BetaBrowserReadConsoleConfig or null`

                                `read_console`'s config overrides.

                                - `defer_loading: optional boolean or null`

                                  Defer loading for this member. Must resolve to the same value on every enabled member of the toolset.

                                - `enabled: optional boolean or null`

                                  Whether this member is offered to the model. Default is per member, per the toolset's documentation. A member whose enabled resolves false is withheld from the served schema.

                              - `read_network: optional BetaBrowserReadNetworkConfig or null`

                                `read_network`'s config overrides.

                                - `defer_loading: optional boolean or null`

                                  Defer loading for this member. Must resolve to the same value on every enabled member of the toolset.

                                - `enabled: optional boolean or null`

                                  Whether this member is offered to the model. Default is per member, per the toolset's documentation. A member whose enabled resolves false is withheld from the served schema.

                              - `read_page: optional BetaBrowserReadPageConfig or null`

                                `read_page`'s config overrides.

                                - `defer_loading: optional boolean or null`

                                  Defer loading for this member. Must resolve to the same value on every enabled member of the toolset.

                                - `enabled: optional boolean or null`

                                  Whether this member is offered to the model. Default is per member, per the toolset's documentation. A member whose enabled resolves false is withheld from the served schema.

                              - `right_click: optional BetaBrowserRightClickConfig or null`

                                `right_click`'s config overrides.

                                - `defer_loading: optional boolean or null`

                                  Defer loading for this member. Must resolve to the same value on every enabled member of the toolset.

                                - `enabled: optional boolean or null`

                                  Whether this member is offered to the model. Default is per member, per the toolset's documentation. A member whose enabled resolves false is withheld from the served schema.

                              - `screenshot: optional BetaBrowserScreenshotConfig or null`

                                `screenshot`'s config overrides.

                                - `defer_loading: optional boolean or null`

                                  Defer loading for this member. Must resolve to the same value on every enabled member of the toolset.

                                - `enabled: optional boolean or null`

                                  Whether this member is offered to the model. Default is per member, per the toolset's documentation. A member whose enabled resolves false is withheld from the served schema.

                              - `scroll: optional BetaBrowserScrollConfig or null`

                                `scroll`'s config overrides.

                                - `defer_loading: optional boolean or null`

                                  Defer loading for this member. Must resolve to the same value on every enabled member of the toolset.

                                - `enabled: optional boolean or null`

                                  Whether this member is offered to the model. Default is per member, per the toolset's documentation. A member whose enabled resolves false is withheld from the served schema.

                              - `scroll_to: optional BetaBrowserScrollToConfig or null`

                                `scroll_to`'s config overrides.

                                - `defer_loading: optional boolean or null`

                                  Defer loading for this member. Must resolve to the same value on every enabled member of the toolset.

                                - `enabled: optional boolean or null`

                                  Whether this member is offered to the model. Default is per member, per the toolset's documentation. A member whose enabled resolves false is withheld from the served schema.

                              - `switch_tab: optional BetaBrowserSwitchTabConfig or null`

                                `switch_tab`'s config overrides.

                                - `defer_loading: optional boolean or null`

                                  Defer loading for this member. Must resolve to the same value on every enabled member of the toolset.

                                - `enabled: optional boolean or null`

                                  Whether this member is offered to the model. Default is per member, per the toolset's documentation. A member whose enabled resolves false is withheld from the served schema.

                              - `triple_click: optional BetaBrowserTripleClickConfig or null`

                                `triple_click`'s config overrides.

                                - `defer_loading: optional boolean or null`

                                  Defer loading for this member. Must resolve to the same value on every enabled member of the toolset.

                                - `enabled: optional boolean or null`

                                  Whether this member is offered to the model. Default is per member, per the toolset's documentation. A member whose enabled resolves false is withheld from the served schema.

                              - `wait: optional BetaBrowserWaitConfig or null`

                                `wait`'s config overrides.

                                - `defer_loading: optional boolean or null`

                                  Defer loading for this member. Must resolve to the same value on every enabled member of the toolset.

                                - `enabled: optional boolean or null`

                                  Whether this member is offered to the model. Default is per member, per the toolset's documentation. A member whose enabled resolves false is withheld from the served schema.

                              - `zoom: optional BetaBrowserZoomConfig or null`

                                `zoom`'s config overrides.

                                - `defer_loading: optional boolean or null`

                                  Defer loading for this member. Must resolve to the same value on every enabled member of the toolset.

                                - `enabled: optional boolean or null`

                                  Whether this member is offered to the model. Default is per member, per the toolset's documentation. A member whose enabled resolves false is withheld from the served schema.

                          - `BetaToolComputerUse20241022 object`

                            - `type: "computer_20241022"`

                            - `display_height_px: number`

                              The height of the display in pixels.

                              minimum: 1

                            - `display_width_px: number`

                              The width of the display in pixels.

                              minimum: 1

                            - `name: "computer"`

                              Name of the tool.

                              This is how the tool will be called by the model and in `tool_use` blocks.

                            - `allowed_callers: optional array of "direct" or "code_execution_20250825" or "code_execution_20260120" or "code_execution_20260521"`

                              - `"direct"`

                              - `"code_execution_20250825"`

                              - `"code_execution_20260120"`

                              - `"code_execution_20260521"`

                            - `cache_control: optional BetaCacheControlEphemeral or null`

                              Create a cache control breakpoint at this content block.

                            - `defer_loading: optional boolean`

                              If true, tool will not be included in initial system prompt. Only loaded when returned via tool_reference from tool search.

                            - `display_number: optional number or null`

                              The X11 display number (e.g. 0, 1) for the display.

                              minimum: 0

                            - `input_examples: optional array of map[unknown]`

                            - `strict: optional boolean`

                              When true, guarantees schema validation on tool names and inputs

                          - `BetaMemoryTool20250818 object`

                            - `type: "memory_20250818"`

                            - `name: "memory"`

                              Name of the tool.

                              This is how the tool will be called by the model and in `tool_use` blocks.

                            - `allowed_callers: optional array of "direct" or "code_execution_20250825" or "code_execution_20260120" or "code_execution_20260521"`

                              - `"direct"`

                              - `"code_execution_20250825"`

                              - `"code_execution_20260120"`

                              - `"code_execution_20260521"`

                            - `cache_control: optional BetaCacheControlEphemeral or null`

                              Create a cache control breakpoint at this content block.

                            - `defer_loading: optional boolean`

                              If true, tool will not be included in initial system prompt. Only loaded when returned via tool_reference from tool search.

                            - `input_examples: optional array of map[unknown]`

                            - `strict: optional boolean`

                              When true, guarantees schema validation on tool names and inputs

                          - `BetaToolComputerUse20250124 object`

                            - `type: "computer_20250124"`

                            - `display_height_px: number`

                              The height of the display in pixels.

                              minimum: 1

                            - `display_width_px: number`

                              The width of the display in pixels.

                              minimum: 1

                            - `name: "computer"`

                              Name of the tool.

                              This is how the tool will be called by the model and in `tool_use` blocks.

                            - `allowed_callers: optional array of "direct" or "code_execution_20250825" or "code_execution_20260120" or "code_execution_20260521"`

                              - `"direct"`

                              - `"code_execution_20250825"`

                              - `"code_execution_20260120"`

                              - `"code_execution_20260521"`

                            - `cache_control: optional BetaCacheControlEphemeral or null`

                              Create a cache control breakpoint at this content block.

                            - `defer_loading: optional boolean`

                              If true, tool will not be included in initial system prompt. Only loaded when returned via tool_reference from tool search.

                            - `display_number: optional number or null`

                              The X11 display number (e.g. 0, 1) for the display.

                              minimum: 0

                            - `input_examples: optional array of map[unknown]`

                            - `strict: optional boolean`

                              When true, guarantees schema validation on tool names and inputs

                          - `BetaToolTextEditor20241022 object`

                            - `type: "text_editor_20241022"`

                            - `name: "str_replace_editor"`

                              Name of the tool.

                              This is how the tool will be called by the model and in `tool_use` blocks.

                            - `allowed_callers: optional array of "direct" or "code_execution_20250825" or "code_execution_20260120" or "code_execution_20260521"`

                              - `"direct"`

                              - `"code_execution_20250825"`

                              - `"code_execution_20260120"`

                              - `"code_execution_20260521"`

                            - `cache_control: optional BetaCacheControlEphemeral or null`

                              Create a cache control breakpoint at this content block.

                            - `defer_loading: optional boolean`

                              If true, tool will not be included in initial system prompt. Only loaded when returned via tool_reference from tool search.

                            - `input_examples: optional array of map[unknown]`

                            - `strict: optional boolean`

                              When true, guarantees schema validation on tool names and inputs

                          - `BetaToolComputerUse20251124 object`

                            - `type: "computer_20251124"`

                            - `display_height_px: number`

                              The height of the display in pixels.

                              minimum: 1

                            - `display_width_px: number`

                              The width of the display in pixels.

                              minimum: 1

                            - `name: "computer"`

                              Name of the tool.

                              This is how the tool will be called by the model and in `tool_use` blocks.

                            - `allowed_callers: optional array of "direct" or "code_execution_20250825" or "code_execution_20260120" or "code_execution_20260521"`

                              - `"direct"`

                              - `"code_execution_20250825"`

                              - `"code_execution_20260120"`

                              - `"code_execution_20260521"`

                            - `cache_control: optional BetaCacheControlEphemeral or null`

                              Create a cache control breakpoint at this content block.

                            - `defer_loading: optional boolean`

                              If true, tool will not be included in initial system prompt. Only loaded when returned via tool_reference from tool search.

                            - `display_number: optional number or null`

                              The X11 display number (e.g. 0, 1) for the display.

                              minimum: 0

                            - `enable_zoom: optional boolean`

                              Whether to enable an action to take a zoomed-in screenshot of the screen.

                            - `input_examples: optional array of map[unknown]`

                            - `strict: optional boolean`

                              When true, guarantees schema validation on tool names and inputs

                          - `BetaComputerToolset20260801 object`

                            The computer toolset: a single `tools[]` entry (carrying no
                            `name`) that declares the computer tool family. The model is
                            served the family's tool with any members disabled via `configs`
                            removed from its schema. Every member is enabled by default, zoom
                            included. The single-tool options `display_number` and
                            `enable_zoom` are not fields of a toolset entry — it carries only
                            `type`, `configs`, and `cache_control`; zoom is controlled
                            via `configs.zoom.enabled`.

                            - `type: "computer_toolset_20260801"`

                            - `cache_control: optional BetaCacheControlEphemeral or null`

                              Create a cache control breakpoint at this content block.

                            - `configs: optional BetaComputerToolsetConfigs or null`

                              Sparse per-member overrides, keyed by member name. Absent, null, and {} are equivalent; a member's defaults apply wherever its key is absent.

                              - `type: optional BetaComputerTypeConfig or null`

                                `type`'s config overrides.

                                - `defer_loading: optional boolean or null`

                                  Defer loading for this member. Must resolve to the same value on every enabled member of the toolset.

                                - `enabled: optional boolean or null`

                                  Whether this member is offered to the model. Default is per member, per the toolset's documentation. A member whose enabled resolves false is withheld from the served schema.

                              - `cursor_position: optional BetaComputerCursorPositionConfig or null`

                                `cursor_position`'s config overrides.

                                - `defer_loading: optional boolean or null`

                                  Defer loading for this member. Must resolve to the same value on every enabled member of the toolset.

                                - `enabled: optional boolean or null`

                                  Whether this member is offered to the model. Default is per member, per the toolset's documentation. A member whose enabled resolves false is withheld from the served schema.

                              - `double_click: optional BetaComputerDoubleClickConfig or null`

                                `double_click`'s config overrides.

                                - `defer_loading: optional boolean or null`

                                  Defer loading for this member. Must resolve to the same value on every enabled member of the toolset.

                                - `enabled: optional boolean or null`

                                  Whether this member is offered to the model. Default is per member, per the toolset's documentation. A member whose enabled resolves false is withheld from the served schema.

                              - `hold_key: optional BetaComputerHoldKeyConfig or null`

                                `hold_key`'s config overrides.

                                - `defer_loading: optional boolean or null`

                                  Defer loading for this member. Must resolve to the same value on every enabled member of the toolset.

                                - `enabled: optional boolean or null`

                                  Whether this member is offered to the model. Default is per member, per the toolset's documentation. A member whose enabled resolves false is withheld from the served schema.

                              - `key: optional BetaComputerKeyConfig or null`

                                `key`'s config overrides.

                                - `defer_loading: optional boolean or null`

                                  Defer loading for this member. Must resolve to the same value on every enabled member of the toolset.

                                - `enabled: optional boolean or null`

                                  Whether this member is offered to the model. Default is per member, per the toolset's documentation. A member whose enabled resolves false is withheld from the served schema.

                              - `left_click: optional BetaComputerLeftClickConfig or null`

                                `left_click`'s config overrides.

                                - `defer_loading: optional boolean or null`

                                  Defer loading for this member. Must resolve to the same value on every enabled member of the toolset.

                                - `enabled: optional boolean or null`

                                  Whether this member is offered to the model. Default is per member, per the toolset's documentation. A member whose enabled resolves false is withheld from the served schema.

                              - `left_click_drag: optional BetaComputerLeftClickDragConfig or null`

                                `left_click_drag`'s config overrides.

                                - `defer_loading: optional boolean or null`

                                  Defer loading for this member. Must resolve to the same value on every enabled member of the toolset.

                                - `enabled: optional boolean or null`

                                  Whether this member is offered to the model. Default is per member, per the toolset's documentation. A member whose enabled resolves false is withheld from the served schema.

                              - `left_mouse_down: optional BetaComputerLeftMouseDownConfig or null`

                                `left_mouse_down`'s config overrides.

                                - `defer_loading: optional boolean or null`

                                  Defer loading for this member. Must resolve to the same value on every enabled member of the toolset.

                                - `enabled: optional boolean or null`

                                  Whether this member is offered to the model. Default is per member, per the toolset's documentation. A member whose enabled resolves false is withheld from the served schema.

                              - `left_mouse_up: optional BetaComputerLeftMouseUpConfig or null`

                                `left_mouse_up`'s config overrides.

                                - `defer_loading: optional boolean or null`

                                  Defer loading for this member. Must resolve to the same value on every enabled member of the toolset.

                                - `enabled: optional boolean or null`

                                  Whether this member is offered to the model. Default is per member, per the toolset's documentation. A member whose enabled resolves false is withheld from the served schema.

                              - `middle_click: optional BetaComputerMiddleClickConfig or null`

                                `middle_click`'s config overrides.

                                - `defer_loading: optional boolean or null`

                                  Defer loading for this member. Must resolve to the same value on every enabled member of the toolset.

                                - `enabled: optional boolean or null`

                                  Whether this member is offered to the model. Default is per member, per the toolset's documentation. A member whose enabled resolves false is withheld from the served schema.

                              - `mouse_move: optional BetaComputerMouseMoveConfig or null`

                                `mouse_move`'s config overrides.

                                - `defer_loading: optional boolean or null`

                                  Defer loading for this member. Must resolve to the same value on every enabled member of the toolset.

                                - `enabled: optional boolean or null`

                                  Whether this member is offered to the model. Default is per member, per the toolset's documentation. A member whose enabled resolves false is withheld from the served schema.

                              - `right_click: optional BetaComputerRightClickConfig or null`

                                `right_click`'s config overrides.

                                - `defer_loading: optional boolean or null`

                                  Defer loading for this member. Must resolve to the same value on every enabled member of the toolset.

                                - `enabled: optional boolean or null`

                                  Whether this member is offered to the model. Default is per member, per the toolset's documentation. A member whose enabled resolves false is withheld from the served schema.

                              - `screenshot: optional BetaComputerScreenshotConfig or null`

                                `screenshot`'s config overrides.

                                - `defer_loading: optional boolean or null`

                                  Defer loading for this member. Must resolve to the same value on every enabled member of the toolset.

                                - `enabled: optional boolean or null`

                                  Whether this member is offered to the model. Default is per member, per the toolset's documentation. A member whose enabled resolves false is withheld from the served schema.

                              - `scroll: optional BetaComputerScrollConfig or null`

                                `scroll`'s config overrides.

                                - `defer_loading: optional boolean or null`

                                  Defer loading for this member. Must resolve to the same value on every enabled member of the toolset.

                                - `enabled: optional boolean or null`

                                  Whether this member is offered to the model. Default is per member, per the toolset's documentation. A member whose enabled resolves false is withheld from the served schema.

                              - `triple_click: optional BetaComputerTripleClickConfig or null`

                                `triple_click`'s config overrides.

                                - `defer_loading: optional boolean or null`

                                  Defer loading for this member. Must resolve to the same value on every enabled member of the toolset.

                                - `enabled: optional boolean or null`

                                  Whether this member is offered to the model. Default is per member, per the toolset's documentation. A member whose enabled resolves false is withheld from the served schema.

                              - `wait: optional BetaComputerWaitConfig or null`

                                `wait`'s config overrides.

                                - `defer_loading: optional boolean or null`

                                  Defer loading for this member. Must resolve to the same value on every enabled member of the toolset.

                                - `enabled: optional boolean or null`

                                  Whether this member is offered to the model. Default is per member, per the toolset's documentation. A member whose enabled resolves false is withheld from the served schema.

                              - `zoom: optional BetaComputerZoomConfig or null`

                                `zoom`'s config overrides.

                                - `defer_loading: optional boolean or null`

                                  Defer loading for this member. Must resolve to the same value on every enabled member of the toolset.

                                - `enabled: optional boolean or null`

                                  Whether this member is offered to the model. Default is per member, per the toolset's documentation. A member whose enabled resolves false is withheld from the served schema.

                          - `BetaToolTextEditor20250124 object`

                            - `type: "text_editor_20250124"`

                            - `name: "str_replace_editor"`

                              Name of the tool.

                              This is how the tool will be called by the model and in `tool_use` blocks.

                            - `allowed_callers: optional array of "direct" or "code_execution_20250825" or "code_execution_20260120" or "code_execution_20260521"`

                              - `"direct"`

                              - `"code_execution_20250825"`

                              - `"code_execution_20260120"`

                              - `"code_execution_20260521"`

                            - `cache_control: optional BetaCacheControlEphemeral or null`

                              Create a cache control breakpoint at this content block.

                            - `defer_loading: optional boolean`

                              If true, tool will not be included in initial system prompt. Only loaded when returned via tool_reference from tool search.

                            - `input_examples: optional array of map[unknown]`

                            - `strict: optional boolean`

                              When true, guarantees schema validation on tool names and inputs

                          - `BetaToolTextEditor20250429 object`

                            - `type: "text_editor_20250429"`

                            - `name: "str_replace_based_edit_tool"`

                              Name of the tool.

                              This is how the tool will be called by the model and in `tool_use` blocks.

                            - `allowed_callers: optional array of "direct" or "code_execution_20250825" or "code_execution_20260120" or "code_execution_20260521"`

                              - `"direct"`

                              - `"code_execution_20250825"`

                              - `"code_execution_20260120"`

                              - `"code_execution_20260521"`

                            - `cache_control: optional BetaCacheControlEphemeral or null`

                              Create a cache control breakpoint at this content block.

                            - `defer_loading: optional boolean`

                              If true, tool will not be included in initial system prompt. Only loaded when returned via tool_reference from tool search.

                            - `input_examples: optional array of map[unknown]`

                            - `strict: optional boolean`

                              When true, guarantees schema validation on tool names and inputs

                          - `BetaToolTextEditor20250728 object`

                            - `type: "text_editor_20250728"`

                            - `name: "str_replace_based_edit_tool"`

                              Name of the tool.

                              This is how the tool will be called by the model and in `tool_use` blocks.

                            - `allowed_callers: optional array of "direct" or "code_execution_20250825" or "code_execution_20260120" or "code_execution_20260521"`

                              - `"direct"`

                              - `"code_execution_20250825"`

                              - `"code_execution_20260120"`

                              - `"code_execution_20260521"`

                            - `cache_control: optional BetaCacheControlEphemeral or null`

                              Create a cache control breakpoint at this content block.

                            - `defer_loading: optional boolean`

                              If true, tool will not be included in initial system prompt. Only loaded when returned via tool_reference from tool search.

                            - `input_examples: optional array of map[unknown]`

                            - `max_characters: optional number or null`

                              Maximum number of characters to display when viewing a file. If not specified, defaults to displaying the full file.

                              minimum: 1

                            - `strict: optional boolean`

                              When true, guarantees schema validation on tool names and inputs

                          - `BetaWebSearchTool20250305 object`

                            - `type: "web_search_20250305"`

                            - `name: "web_search"`

                              Name of the tool.

                              This is how the tool will be called by the model and in `tool_use` blocks.

                            - `allowed_callers: optional array of "direct" or "code_execution_20250825" or "code_execution_20260120" or "code_execution_20260521"`

                              - `"direct"`

                              - `"code_execution_20250825"`

                              - `"code_execution_20260120"`

                              - `"code_execution_20260521"`

                            - `allowed_domains: optional array of string or null`

                              If provided, only these domains will be included in results. Cannot be used alongside `blocked_domains`.

                            - `blocked_domains: optional array of string or null`

                              If provided, these domains will never appear in results. Cannot be used alongside `allowed_domains`.

                            - `cache_control: optional BetaCacheControlEphemeral or null`

                              Create a cache control breakpoint at this content block.

                            - `defer_loading: optional boolean`

                              If true, tool will not be included in initial system prompt. Only loaded when returned via tool_reference from tool search.

                            - `max_uses: optional number or null`

                              Maximum number of times the tool can be used in the API request.

                              minimum: 1

                            - `strict: optional boolean`

                              When true, guarantees schema validation on tool names and inputs

                            - `user_location: optional BetaUserLocation or null`

                              Parameters for the user's location. Used to provide more relevant search results.

                              - `type: "approximate"`

                              - `city: optional string or null`

                                The city of the user.

                                minLength: 1, maxLength: 255

                              - `country: optional string or null`

                                The two letter [ISO country code](https://en.wikipedia.org/wiki/ISO_3166-1_alpha-2) of the user.

                                minLength: 2, maxLength: 2

                              - `region: optional string or null`

                                The region of the user.

                                minLength: 1, maxLength: 255

                              - `timezone: optional string or null`

                                The [IANA timezone](https://nodatime.org/TimeZones) of the user.

                                minLength: 1, maxLength: 255

                          - `BetaWebFetchTool20250910 object`

                            - `type: "web_fetch_20250910"`

                            - `name: "web_fetch"`

                              Name of the tool.

                              This is how the tool will be called by the model and in `tool_use` blocks.

                            - `allowed_callers: optional array of "direct" or "code_execution_20250825" or "code_execution_20260120" or "code_execution_20260521"`

                              - `"direct"`

                              - `"code_execution_20250825"`

                              - `"code_execution_20260120"`

                              - `"code_execution_20260521"`

                            - `allowed_domains: optional array of string or null`

                              List of domains to allow fetching from

                            - `blocked_domains: optional array of string or null`

                              List of domains to block fetching from

                            - `cache_control: optional BetaCacheControlEphemeral or null`

                              Create a cache control breakpoint at this content block.

                            - `citations: optional BetaCitationsConfigParam or null`

                              Citations configuration for fetched documents. Citations are disabled by default.

                              - `enabled: optional boolean`

                            - `defer_loading: optional boolean`

                              If true, tool will not be included in initial system prompt. Only loaded when returned via tool_reference from tool search.

                            - `max_content_tokens: optional number or null`

                              Maximum number of tokens used by including web page text content in the context. The limit is approximate and does not apply to binary content such as PDFs.

                              minimum: 1

                            - `max_uses: optional number or null`

                              Maximum number of times the tool can be used in the API request.

                              minimum: 1

                            - `strict: optional boolean`

                              When true, guarantees schema validation on tool names and inputs

                            - `url_sources: optional BetaWebFetchURLSources or null`

                              Which sources contribute to the set of URLs the tool may fetch. Omitted means every source.

                              - `client_tool_results: optional BetaWebFetchURLSourceAll or BetaWebFetchURLSourceNone or BetaWebFetchURLSourceOnly or BetaWebFetchURLSourceExcept`

                                Which client tools' results contribute fetchable URLs: "all", "none", or an only or except list of client tool names from tools[].

                                - `BetaWebFetchURLSourceAll object`

                                  The `url_sources` variant under which a source contributes in
                                  full: every result of the tool filter's source, or all user input.

                                  - `type: "all"`

                                - `BetaWebFetchURLSourceNone object`

                                  The `url_sources` variant under which a source contributes nothing:
                                  no result of the tool filter's source, or no user input.

                                  - `type: "none"`

                                - `BetaWebFetchURLSourceOnly object`

                                  The tool filter variant under which only the named tools' results
                                  contribute.

                                  - `type: "only"`

                                  - `tools: array of BetaWebFetchURLSourceToolReference`

                                    - `type: "tool_reference"`

                                    - `name: string`

                                - `BetaWebFetchURLSourceExcept object`

                                  The tool filter variant under which every result but the named
                                  tools' contributes.

                                  - `type: "except"`

                                  - `tools: array of BetaWebFetchURLSourceToolReference`

                                    - `type: "tool_reference"`

                                    - `name: string`

                              - `server_tool_results: optional BetaWebFetchURLSourceAll or BetaWebFetchURLSourceNone or BetaWebFetchURLSourceOnly or BetaWebFetchURLSourceExcept`

                                Which server tools' results contribute fetchable URLs: "all", "none", or an only or except list of server tool names from tools[]; only web_search and web_fetch results ever contribute.

                                - `BetaWebFetchURLSourceAll object`

                                  The `url_sources` variant under which a source contributes in
                                  full: every result of the tool filter's source, or all user input.

                                - `BetaWebFetchURLSourceNone object`

                                  The `url_sources` variant under which a source contributes nothing:
                                  no result of the tool filter's source, or no user input.

                                - `BetaWebFetchURLSourceOnly object`

                                  The tool filter variant under which only the named tools' results
                                  contribute.

                                - `BetaWebFetchURLSourceExcept object`

                                  The tool filter variant under which every result but the named
                                  tools' contributes.

                              - `user_input: optional BetaWebFetchURLSourceAll or BetaWebFetchURLSourceNone`

                                Whether URLs in user messages are fetchable: "all" or "none".

                                - `BetaWebFetchURLSourceAll object`

                                  The `url_sources` variant under which a source contributes in
                                  full: every result of the tool filter's source, or all user input.

                                - `BetaWebFetchURLSourceNone object`

                                  The `url_sources` variant under which a source contributes nothing:
                                  no result of the tool filter's source, or no user input.

                          - `BetaWebSearchTool20260209 object`

                            - `type: "web_search_20260209"`

                            - `name: "web_search"`

                              Name of the tool.

                              This is how the tool will be called by the model and in `tool_use` blocks.

                            - `allowed_callers: optional array of "direct" or "code_execution_20250825" or "code_execution_20260120" or "code_execution_20260521"`

                              - `"direct"`

                              - `"code_execution_20250825"`

                              - `"code_execution_20260120"`

                              - `"code_execution_20260521"`

                            - `allowed_domains: optional array of string or null`

                              If provided, only these domains will be included in results. Cannot be used alongside `blocked_domains`.

                            - `blocked_domains: optional array of string or null`

                              If provided, these domains will never appear in results. Cannot be used alongside `allowed_domains`.

                            - `cache_control: optional BetaCacheControlEphemeral or null`

                              Create a cache control breakpoint at this content block.

                            - `defer_loading: optional boolean`

                              If true, tool will not be included in initial system prompt. Only loaded when returned via tool_reference from tool search.

                            - `max_uses: optional number or null`

                              Maximum number of times the tool can be used in the API request.

                              minimum: 1

                            - `strict: optional boolean`

                              When true, guarantees schema validation on tool names and inputs

                            - `user_location: optional BetaUserLocation or null`

                              Parameters for the user's location. Used to provide more relevant search results.

                          - `BetaWebFetchTool20260209 object`

                            - `type: "web_fetch_20260209"`

                            - `name: "web_fetch"`

                              Name of the tool.

                              This is how the tool will be called by the model and in `tool_use` blocks.

                            - `allowed_callers: optional array of "direct" or "code_execution_20250825" or "code_execution_20260120" or "code_execution_20260521"`

                              - `"direct"`

                              - `"code_execution_20250825"`

                              - `"code_execution_20260120"`

                              - `"code_execution_20260521"`

                            - `allowed_domains: optional array of string or null`

                              List of domains to allow fetching from

                            - `blocked_domains: optional array of string or null`

                              List of domains to block fetching from

                            - `cache_control: optional BetaCacheControlEphemeral or null`

                              Create a cache control breakpoint at this content block.

                            - `citations: optional BetaCitationsConfigParam or null`

                              Citations configuration for fetched documents. Citations are disabled by default.

                            - `defer_loading: optional boolean`

                              If true, tool will not be included in initial system prompt. Only loaded when returned via tool_reference from tool search.

                            - `max_content_tokens: optional number or null`

                              Maximum number of tokens used by including web page text content in the context. The limit is approximate and does not apply to binary content such as PDFs.

                              minimum: 1

                            - `max_uses: optional number or null`

                              Maximum number of times the tool can be used in the API request.

                              minimum: 1

                            - `strict: optional boolean`

                              When true, guarantees schema validation on tool names and inputs

                            - `url_sources: optional BetaWebFetchURLSources or null`

                              Which sources contribute to the set of URLs the tool may fetch. Omitted means every source.

                          - `BetaWebFetchTool20260309 object`

                            Web fetch tool with use_cache parameter for bypassing cached content.

                            - `type: "web_fetch_20260309"`

                            - `name: "web_fetch"`

                              Name of the tool.

                              This is how the tool will be called by the model and in `tool_use` blocks.

                            - `allowed_callers: optional array of "direct" or "code_execution_20250825" or "code_execution_20260120" or "code_execution_20260521"`

                              - `"direct"`

                              - `"code_execution_20250825"`

                              - `"code_execution_20260120"`

                              - `"code_execution_20260521"`

                            - `allowed_domains: optional array of string or null`

                              List of domains to allow fetching from

                            - `blocked_domains: optional array of string or null`

                              List of domains to block fetching from

                            - `cache_control: optional BetaCacheControlEphemeral or null`

                              Create a cache control breakpoint at this content block.

                            - `citations: optional BetaCitationsConfigParam or null`

                              Citations configuration for fetched documents. Citations are disabled by default.

                            - `defer_loading: optional boolean`

                              If true, tool will not be included in initial system prompt. Only loaded when returned via tool_reference from tool search.

                            - `max_content_tokens: optional number or null`

                              Maximum number of tokens used by including web page text content in the context. The limit is approximate and does not apply to binary content such as PDFs.

                              minimum: 1

                            - `max_uses: optional number or null`

                              Maximum number of times the tool can be used in the API request.

                              minimum: 1

                            - `strict: optional boolean`

                              When true, guarantees schema validation on tool names and inputs

                            - `url_sources: optional BetaWebFetchURLSources or null`

                              Which sources contribute to the set of URLs the tool may fetch. Omitted means every source.

                            - `use_cache: optional boolean`

                              Whether to use cached content. Set to false to bypass the cache and fetch fresh content. Only set to false when the user explicitly requests fresh content or when fetching rapidly-changing sources.

                          - `BetaWebSearchTool20260318 object`

                            - `type: "web_search_20260318"`

                            - `name: "web_search"`

                              Name of the tool.

                              This is how the tool will be called by the model and in `tool_use` blocks.

                            - `allowed_callers: optional array of "direct" or "code_execution_20250825" or "code_execution_20260120" or "code_execution_20260521"`

                              - `"direct"`

                              - `"code_execution_20250825"`

                              - `"code_execution_20260120"`

                              - `"code_execution_20260521"`

                            - `allowed_domains: optional array of string or null`

                              If provided, only these domains will be included in results. Cannot be used alongside `blocked_domains`.

                            - `blocked_domains: optional array of string or null`

                              If provided, these domains will never appear in results. Cannot be used alongside `allowed_domains`.

                            - `cache_control: optional BetaCacheControlEphemeral or null`

                              Create a cache control breakpoint at this content block.

                            - `defer_loading: optional boolean`

                              If true, tool will not be included in initial system prompt. Only loaded when returned via tool_reference from tool search.

                            - `max_uses: optional number or null`

                              Maximum number of times the tool can be used in the API request.

                              minimum: 1

                            - `response_inclusion: optional "full" or "excluded"`

                              How this tool's result blocks appear in the API response when the result was consumed by a completed code_execution call in the same turn. 'full' returns the complete content (default). 'excluded' drops the nested server_tool_use and result block pair entirely. Results from direct calls, or from code_execution calls that paused before completing, are always returned in full so they can be sent back on the next turn.

                              - `"full"`

                              - `"excluded"`

                            - `strict: optional boolean`

                              When true, guarantees schema validation on tool names and inputs

                            - `user_location: optional BetaUserLocation or null`

                              Parameters for the user's location. Used to provide more relevant search results.

                          - `BetaWebFetchTool20260318 object`

                            - `type: "web_fetch_20260318"`

                            - `name: "web_fetch"`

                              Name of the tool.

                              This is how the tool will be called by the model and in `tool_use` blocks.

                            - `allowed_callers: optional array of "direct" or "code_execution_20250825" or "code_execution_20260120" or "code_execution_20260521"`

                              - `"direct"`

                              - `"code_execution_20250825"`

                              - `"code_execution_20260120"`

                              - `"code_execution_20260521"`

                            - `allowed_domains: optional array of string or null`

                              List of domains to allow fetching from

                            - `blocked_domains: optional array of string or null`

                              List of domains to block fetching from

                            - `cache_control: optional BetaCacheControlEphemeral or null`

                              Create a cache control breakpoint at this content block.

                            - `citations: optional BetaCitationsConfigParam or null`

                              Citations configuration for fetched documents. Citations are disabled by default.

                            - `defer_loading: optional boolean`

                              If true, tool will not be included in initial system prompt. Only loaded when returned via tool_reference from tool search.

                            - `max_content_tokens: optional number or null`

                              Maximum number of tokens used by including web page text content in the context. The limit is approximate and does not apply to binary content such as PDFs.

                              minimum: 1

                            - `max_uses: optional number or null`

                              Maximum number of times the tool can be used in the API request.

                              minimum: 1

                            - `response_inclusion: optional "full" or "excluded"`

                              How this tool's result blocks appear in the API response when the result was consumed by a completed code_execution call in the same turn. 'full' returns the complete content (default). 'excluded' drops the nested server_tool_use and result block pair entirely. Results from direct calls, or from code_execution calls that paused before completing, are always returned in full so they can be sent back on the next turn.

                              - `"full"`

                              - `"excluded"`

                            - `strict: optional boolean`

                              When true, guarantees schema validation on tool names and inputs

                            - `url_sources: optional BetaWebFetchURLSources or null`

                              Which sources contribute to the set of URLs the tool may fetch. Omitted means every source.

                            - `use_cache: optional boolean`

                              Whether to use cached content. Set to false to bypass the cache and fetch fresh content. Only set to false when the user explicitly requests fresh content or when fetching rapidly-changing sources.

                          - `BetaAdvisorTool20260301 object`

                            - `type: "advisor_20260301"`

                            - `model: Model`

                              The model that will complete your prompt.

                              See [models](https://docs.anthropic.com/en/docs/models-overview) for additional details and options.

                              - `"claude-opus-5-6"`

                                Powerful intelligence for coding, knowledge work, and long-running agents

                              - `"claude-sonnet-5-6"`

                                Efficient model for coding and agents

                              - `"claude-fable-5-2"`

                                Built for the most ambitious work in coding, enterprise workflows, and the sciences

                              - `"claude-mythos-5-2"`

                                Built for the most demanding cybersecurity and life sciences research, available through verification programs

                              - `"claude-haiku-5-5"`

                                Fastest model for high-volume, real-time tasks

                              - `"claude-sonnet-5-5"`

                                Efficient model for coding and agents

                              - `"claude-fable-5-1"`

                                Frontier intelligence for ambitious tasks across coding, scientific discovery, and enterprise workflows

                              - `"claude-opus-5-5"`

                                Powerful intelligence for coding, knowledge work, and long-running agents

                              - `"claude-mythos-5-1"`

                                Our most capable model for cybersecurity and biology research, available through trusted access programs

                              - `"claude-sonnet-5"`

                                Efficient model for coding and agents

                              - `"claude-fable-5"`

                                Next generation of intelligence for the hardest knowledge work and coding problems

                              - `"claude-mythos-5"`

                                Most capable model for cybersecurity and biology research

                              - `"claude-opus-5"`

                                Powerful intelligence for long-running agents and coding

                              - `"claude-opus-4-8"`

                                Powerful intelligence for long-running agents and coding

                              - `"claude-opus-4-7"`

                                Powerful intelligence for long-running agents and coding

                              - `"claude-opus-4-6"`

                                Powerful intelligence for long-running agents and coding

                              - `"claude-sonnet-4-6"`

                                Best combination of speed and intelligence

                              - `"claude-haiku-4-5"`

                              - `"claude-haiku-4-5-20251001"`

                              - `"claude-opus-4-5"`

                                **Deprecated**: Will reach end-of-life on January 22, 2027. Please migrate to claude-opus-5-5. Visit https://docs.anthropic.com/en/docs/resources/model-deprecations for more information.

                                Powerful intelligence for long-running agents and coding

                              - `"claude-opus-4-5-20251101"`

                                **Deprecated**: Will reach end-of-life on January 22, 2027. Please migrate to claude-opus-5-5. Visit https://docs.anthropic.com/en/docs/resources/model-deprecations for more information.

                                Powerful intelligence for long-running agents and coding

                              - `string`

                            - `name: "advisor"`

                              Name of the tool.

                              This is how the tool will be called by the model and in `tool_use` blocks.

                            - `allowed_callers: optional array of "direct" or "code_execution_20250825" or "code_execution_20260120" or "code_execution_20260521"`

                              - `"direct"`

                              - `"code_execution_20250825"`

                              - `"code_execution_20260120"`

                              - `"code_execution_20260521"`

                            - `cache_control: optional BetaCacheControlEphemeral or null`

                              Create a cache control breakpoint at this content block.

                            - `caching: optional BetaCacheControlEphemeral or null`

                              Caching for the advisor's own prompt. When set, each advisor call writes a cache entry at the given TTL so subsequent calls in the same conversation read the stable prefix. When omitted, the advisor prompt is not cached.

                            - `defer_loading: optional boolean`

                              If true, tool will not be included in initial system prompt. Only loaded when returned via tool_reference from tool search.

                            - `max_tokens: optional number or null`

                              Bounds the advisor's total output (thinking + text) per call. When the advisor hits this cap, the returned advisor_result or advisor_redacted_result block carries stop_reason='max_tokens', and a truncation note is appended to the advice text the worker model sees (inside the encrypted blob in redacted mode). When set, the API also passes the advisor its remaining-token budget, so the advisor shapes its output toward the cap. When omitted, the advisor model's default output cap applies and the API doesn't pass a budget.

                              minimum: 1024

                            - `max_uses: optional number or null`

                              Maximum number of times the tool can be used in the API request.

                              minimum: 1

                            - `strict: optional boolean`

                              When true, guarantees schema validation on tool names and inputs

                          - `BetaToolSearchToolBM25_20251119 object`

                            - `type: "tool_search_tool_bm25_20251119" or "tool_search_tool_bm25"`

                              - `"tool_search_tool_bm25_20251119"`

                              - `"tool_search_tool_bm25"`

                            - `name: "tool_search_tool_bm25"`

                              Name of the tool.

                              This is how the tool will be called by the model and in `tool_use` blocks.

                            - `allowed_callers: optional array of "direct" or "code_execution_20250825" or "code_execution_20260120" or "code_execution_20260521"`

                              - `"direct"`

                              - `"code_execution_20250825"`

                              - `"code_execution_20260120"`

                              - `"code_execution_20260521"`

                            - `cache_control: optional BetaCacheControlEphemeral or null`

                              Create a cache control breakpoint at this content block.

                            - `defer_loading: optional boolean`

                              If true, tool will not be included in initial system prompt. Only loaded when returned via tool_reference from tool search.

                            - `strict: optional boolean`

                              When true, guarantees schema validation on tool names and inputs

                          - `BetaToolSearchToolRegex20251119 object`

                            - `type: "tool_search_tool_regex_20251119" or "tool_search_tool_regex"`

                              - `"tool_search_tool_regex_20251119"`

                              - `"tool_search_tool_regex"`

                            - `name: "tool_search_tool_regex"`

                              Name of the tool.

                              This is how the tool will be called by the model and in `tool_use` blocks.

                            - `allowed_callers: optional array of "direct" or "code_execution_20250825" or "code_execution_20260120" or "code_execution_20260521"`

                              - `"direct"`

                              - `"code_execution_20250825"`

                              - `"code_execution_20260120"`

                              - `"code_execution_20260521"`

                            - `cache_control: optional BetaCacheControlEphemeral or null`

                              Create a cache control breakpoint at this content block.

                            - `defer_loading: optional boolean`

                              If true, tool will not be included in initial system prompt. Only loaded when returned via tool_reference from tool search.

                            - `strict: optional boolean`

                              When true, guarantees schema validation on tool names and inputs

                          - `BetaMCPToolset object`

                            Configuration for a group of tools from an MCP server.

                            Allows configuring enabled status and defer_loading for all tools
                            from an MCP server, with optional per-tool overrides.

                            - `type: "mcp_toolset"`

                            - `mcp_server_name: string`

                              Name of the MCP server to configure tools for

                              minLength: 1, maxLength: 255

                            - `cache_control: optional BetaCacheControlEphemeral or null`

                              Create a cache control breakpoint at this content block.

                            - `configs: optional map[BetaMCPToolConfig] or null`

                              Configuration overrides for specific tools, keyed by tool name

                              - `defer_loading: optional boolean`

                              - `enabled: optional boolean`

                            - `default_config: optional BetaMCPToolDefaultConfig`

                              Default configuration applied to all tools from this server

                              - `defer_loading: optional boolean`

                              - `enabled: optional boolean`

                            - `tools: optional array of BetaMCPToolParam or null`

                              The server's tool listing, pinned: when present, the server is not asked for its tools before sampling and exactly these entries, with `default_config` and `configs` applied, are the toolset's tools. Copy it from the `mcp_tool_listing` block of an earlier response.

                              - `input_schema: map[unknown]`

                                The tool's input schema as the MCP server lists it, verbatim.

                              - `name: string`

                                The tool's name as the MCP server lists it (not prefixed with the server name).

                                minLength: 1

                              - `description: optional string or null`

                                The tool's description as the MCP server lists it.

                          - `BetaWaitTool20261101 object`

                            The tool that the model calls when it has nothing to do until a running
                            tool call has a result.

                            Declare it from the first request of a conversation, so that `tools` does not
                            change midway. A request must declare it once `messages` holds a `tool_result`
                            whose `status` is `running`, or a later result for the same call.

                            The API does not wait. After a `wait` call, send your next request when a
                            result is ready, or when any `timeout_seconds` in the `wait` call's input or
                            your `max_wait_seconds` has passed. In that request, answer the `wait` call
                            with a `tool_result` of its own, and send each ready result as a `tool_result`
                            with the `tool_use_id` of the call that it belongs to.

                            - `type: "wait_20261101"`

                            - `name: "wait"`

                              Name of the tool.

                              This is how the tool will be called by the model and in `tool_use` blocks.

                            - `cache_control: optional BetaCacheControlEphemeral or null`

                              Create a cache control breakpoint at this content block.

                            - `max_wait_seconds: optional number`

                              The longest that one wait may last, in seconds. The model is told this limit. The API does not enforce it, so your code must end the wait.

                              minimum: 1, maximum: 86400

                  - `BetaResponseToolRemovalBlock object`

                    An entry of a `compaction` block's `tool_changes`: a tool of the
                    request's `tools` (or an MCP tool or toolset) that the compacted range
                    withdrew. Send it back unchanged.

                    - `type: "tool_removal"`

                      default: tool_removal

                    - `tool: BetaResponseToolChangeToolReference or BetaResponseToolChangeMCPToolReference or BetaResponseToolChangeMCPToolsetReference`

                      A reference to the withdrawn `tools` entry, MCP tool or MCP toolset.

                      - `BetaResponseToolChangeToolReference object`

                        Reference to a single tool, by the name the model uses to call it, as
                        a `compaction` block's `tool_changes` entry reports it: a tool
                        declared in `tools` or defined by an earlier `tool_addition` block.
                        Send it back unchanged with the block.

                      - `BetaResponseToolChangeMCPToolReference object`

                        Reference to a single MCP tool, by its server and its name on that
                        server, as a `compaction` block's `tool_changes` entry reports it.
                        Send it back unchanged with the block.

                      - `BetaResponseToolChangeMCPToolsetReference object`

                        Reference to every tool in the named MCP server's toolset, as a
                        `compaction` block's `tool_changes` entry reports it. Send it back
                        unchanged with the block.

              - `BetaFallbackBlock object`

                Marks the point in `content` where one model's output gives way to the next.

                One block appears per hop where a preceding model actually ran this turn and
                declined. A turn where no preceding model ran and declined has no such
                boundary and carries no block — the signal for whether a fallback model
                served the response is the presence of a `fallback_message` entry in
                `usage.iterations`, not this block.

                The block is treated like a server-tool content block for streaming: it
                arrives via the standard `content_block_start` / `content_block_stop`
                pair and carries no deltas.

                - `type: "fallback"`

                  default: fallback

                - `from: BetaFallbackInfo`

                  The model whose output ends at this point — the model that declined at this hop. When the declining hop is the requested model, its `model` echoes the top-level `model` string the caller sent (alias or canonical); when the declining hop is a fallback model, its `model` is that model's canonical id.

                  - `model: Model`

                    The model that will complete your prompt.

                    See [models](https://docs.anthropic.com/en/docs/models-overview) for additional details and options.

                - `to: BetaFallbackInfo`

                  The fallback model producing the content that follows this block. Its `model` is always the canonical id.

                - `trigger: BetaFallbackRefusalTrigger`

                  What caused the `from` model to hand over at this hop.

                  - `type: "refusal"`

                    default: refusal

                  - `category: "cyber" or "bio" or "frontier_llm" or 3 more or null`

                    The policy category that triggered the `from` model's refusal at this hop. `null` when the refusal doesn't map to a named category. Same vocabulary as `stop_details.category`.

                    - `"cyber"`

                      The request could enable cyber harm, such as malware or exploit development. Benign cybersecurity work can also trigger this category.

                    - `"bio"`

                      The request could enable biological harm, such as dangerous lab methods. Beneficial life sciences work can also trigger this category.

                    - `"frontier_llm"`

                      The request may involve work that could speed up frontier AI development. Adjacent AI research work can also trigger this category.

                    - `"reasoning_extraction"`

                      The request asks the model to reproduce its internal reasoning in the response text. To get reasoning in a structured form instead, use [adaptive thinking](https://platform.claude.com/docs/en/build-with-claude/adaptive-thinking?sdk=http).

                    - `"general_harms"`

                      The request could be related to an area that was determined as harmful. Benign work might sometimes trigger this category.

                    - `"cryptanalysis"`

                      The request could help with research aimed at breaking widely used cryptography deployed in real-world systems, including legacy or deprecated schemes, or at solving the math problems that this cryptography relies on. Benign math and cybersecurity work can also trigger this category.

              - `BetaMCPToolListingBlock object`

                The tool listing the server fetched from an MCP server while producing
                this response. Send the assistant message back unchanged, this block
                included, so later requests use this listing instead of asking the MCP
                server again.

                - `type: "mcp_tool_listing"`

                  default: mcp_tool_listing

                - `mcp_server_name: string`

                - `tools: array of BetaMCPTool`

                  - `input_schema: map[unknown]`

                  - `name: string`

                  - `description: optional string`

            - `context_management: BetaContextManagementResponse or null`

              Context management response.

              Information about context management strategies applied during the request.

              - `applied_edits: array of BetaClearToolUses20250919EditResponse or BetaClearThinking20251015EditResponse`

                List of context management edits that were applied.

                - `BetaClearToolUses20250919EditResponse object`

                  - `type: "clear_tool_uses_20250919"`

                    The type of context management edit applied.

                    default: clear_tool_uses_20250919

                  - `cleared_input_tokens: number`

                    Number of input tokens cleared by this edit.

                    minimum: 0

                  - `cleared_tool_uses: number`

                    Number of tool uses that were cleared.

                    minimum: 0

                - `BetaClearThinking20251015EditResponse object`

                  - `type: "clear_thinking_20251015"`

                    The type of context management edit applied.

                    default: clear_thinking_20251015

                  - `cleared_input_tokens: number`

                    Number of input tokens cleared by this edit.

                    minimum: 0

                  - `cleared_thinking_turns: number`

                    Number of thinking turns that were cleared.

                    minimum: 0

            - `diagnostics: BetaDiagnostics or null`

              Request-level diagnostics. `null` when the request did not supply `diagnostics`, or when it did and no prompt-cache divergence was detected.

              - `cache_miss_reason: BetaCacheMissReason or null`

                Explains why the prompt cache could not fully reuse the prefix from the request identified by `diagnostics.previous_message_id`. `null` means diagnosis is still pending — the response was serialized before the background comparison completed.

                - `BetaCacheMissModelChanged object`

                  A `cache_miss_reason` for a request whose `model` or `speed` differs from the previous request's.

                  See the [cache diagnostics guide](https://platform.claude.com/docs/en/build-with-claude/cache-diagnostics?sdk=http#cache-miss-reason-types) to learn what to change for each reason.

                  - `type: "model_changed"`

                    default: model_changed

                  - `cache_missed_input_tokens: number`

                    Approximate number of input tokens that would have been read from cache had the prefix matched the previous request.

                - `BetaCacheMissSystemChanged object`

                  A `cache_miss_reason` for a request whose `system` differs from the previous request's.

                  See the [cache diagnostics guide](https://platform.claude.com/docs/en/build-with-claude/cache-diagnostics?sdk=http#cache-miss-reason-types) to learn what to change for each reason.

                  - `type: "system_changed"`

                    default: system_changed

                  - `cache_missed_input_tokens: number`

                    Approximate number of input tokens that would have been read from cache had the prefix matched the previous request.

                - `BetaCacheMissToolsChanged object`

                  A `cache_miss_reason` for a request whose `tools` differ from the previous request's, for example because tools were added, removed, or reordered.

                  See the [cache diagnostics guide](https://platform.claude.com/docs/en/build-with-claude/cache-diagnostics?sdk=http#cache-miss-reason-types) to learn what to change for each reason.

                  - `type: "tools_changed"`

                    default: tools_changed

                  - `cache_missed_input_tokens: number`

                    Approximate number of input tokens that would have been read from cache had the prefix matched the previous request.

                - `BetaCacheMissMessagesChanged object`

                  A `cache_miss_reason` for a request whose `messages` differ from the previous request's in an earlier entry, instead of only having entries appended. The `model`, `system`, and `tools` match.

                  See the [cache diagnostics guide](https://platform.claude.com/docs/en/build-with-claude/cache-diagnostics?sdk=http#cache-miss-reason-types) to learn what to change for each reason.

                  - `type: "messages_changed"`

                    default: messages_changed

                  - `cache_missed_input_tokens: number`

                    Approximate number of input tokens that would have been read from cache had the prefix matched the previous request.

                - `BetaCacheMissPreviousMessageNotFound object`

                  A `cache_miss_reason` for when the API doesn't have a stored record of the request that `diagnostics.previous_message_id` references.

                  This doesn't mean that this request changed.

                  See the [cache diagnostics guide](https://platform.claude.com/docs/en/build-with-claude/cache-diagnostics?sdk=http#cache-miss-reason-types) to learn what to change for each reason.

                  - `type: "previous_message_not_found"`

                    default: previous_message_not_found

                - `BetaCacheMissUnavailable object`

                  A `cache_miss_reason` for when the API can't give a diagnosis. The request itself was processed normally.

                  This includes a request whose `model`, `system`, and `tools` match the previous request's but whose other prompt-affecting parameters, such as `thinking` or `tool_choice`, differ.

                  See the [cache diagnostics guide](https://platform.claude.com/docs/en/build-with-claude/cache-diagnostics?sdk=http#cache-miss-reason-types) to learn what to change for each reason.

                  - `type: "unavailable"`

                    default: unavailable

            - `model: Model`

              The model that will complete your prompt.

              See [models](https://docs.anthropic.com/en/docs/models-overview) for additional details and options.

            - `role: "assistant"`

              Conversational role of the generated message.

              This will always be `"assistant"`.

              default: assistant

            - `stop_details: BetaStopDetails or null`

              Structured information about why model output stopped.

              This is `null` when the `stop_reason` has no additional detail to report.

              - `BetaRefusalStopDetails object`

                Structured information about a refusal.

                - `type: "refusal"`

                  default: refusal

                - `category: "cyber" or "bio" or "frontier_llm" or 3 more or null`

                  The policy category that triggered the refusal.

                  `null` when the refusal doesn't map to a named category.

                  - `"cyber"`

                    The request could enable cyber harm, such as malware or exploit development. Benign cybersecurity work can also trigger this category.

                  - `"bio"`

                    The request could enable biological harm, such as dangerous lab methods. Beneficial life sciences work can also trigger this category.

                  - `"frontier_llm"`

                    The request may involve work that could speed up frontier AI development. Adjacent AI research work can also trigger this category.

                  - `"reasoning_extraction"`

                    The request asks the model to reproduce its internal reasoning in the response text. To get reasoning in a structured form instead, use [adaptive thinking](https://platform.claude.com/docs/en/build-with-claude/adaptive-thinking?sdk=http).

                  - `"general_harms"`

                    The request could be related to an area that was determined as harmful. Benign work might sometimes trigger this category.

                  - `"cryptanalysis"`

                    The request could help with research aimed at breaking widely used cryptography deployed in real-world systems, including legacy or deprecated schemes, or at solving the math problems that this cryptography relies on. Benign math and cybersecurity work can also trigger this category.

                - `explanation: string or null`

                  Human-readable explanation of the refusal.

                  This text is not guaranteed to be stable. `null` when no explanation is available for the category.

                - `fallback_credit_token: string or null`

                  Opaque code that refunds the cache-miss cost when retrying this refused
                  request on the fallback model. Pass it as `fallback_credit_token` on the
                  retry request. Expires 5 minutes after the refusal.

                  The retry is sent either with the same request body (`system`, `messages`,
                  `tools`, and other render-shaping fields), or with the same body plus one
                  appended `assistant` message whose content is the partial text (with any
                  trailing whitespace stripped from the final text block) and paired
                  server-tool blocks from this refusal — which also authorizes that
                  appended turn as an assistant-prefill continuation on models that otherwise
                  disallow prefill. A token minted mid-server-tool-loop whose partial content
                  was continuable may only be redeemed the second way — if a same-body retry
                  is rejected with a 400 saying the token must be redeemed by continuing the
                  partial response, retry the second way instead. Either way: same workspace,
                  same platform; a mismatch is a 400. Resending a token for an already-warm
                  prefix is permitted but yields no additional credit.

                  `null` when the refused model isn't eligible for a fallback credit.

                - `fallback_has_prefill_claim: boolean or null`

                  Whether the accompanying `fallback_credit_token` may be redeemed with the
                  appended-assistant retry form. Only set when `fallback_credit_token` is
                  present.

                  `true`: retry by resending the same request body plus one appended
                  `assistant` message whose content is this response's `content` with any
                  trailing whitespace stripped from the final text block and unpaired
                  `tool_use` blocks omitted (the same appended-turn shape described on
                  `fallback_credit_token`), with the token attached. `false`: retry by
                  resending the original request body unchanged, with the token attached —
                  the appended-assistant form is not available for this refusal (no
                  continuable partial content, or the request uses `output_format` or a
                  `tool_choice` that forces tool use). One exception: when the request used
                  `output_format` or a forced `tool_choice` and the refusal arrived after
                  server tools (including MCP connector tools) had already executed, the
                  token may not be redeemable by either retry form; if the exact-body retry
                  is then rejected with a 400 saying the token must be redeemed by
                  continuing the partial response, discard the token and retry without it.

                  Advisory: if an appended-assistant retry is rejected with a 400 despite
                  `true`, fall back to resending the original request body with the token.

                - `recommended_model: string or null`

                  The server's suggested retry target for this refusal. Populated when a fallback attempt could not be made (the fallback model's rate limit was exhausted, or it was overloaded); names the fallback model the caller can retry directly. Null otherwise.

                - `resumption: BetaRefusalStopDetailsResumption or null`

                  Whether another model can take over the turn with a token. `null` when the request does not enable `resumption`. When it is set, `fallback_credit_token` and `fallback_has_prefill_claim` are `null`.

                  - `BetaResumptionAvailableOnOtherModel object`

                    This refusal has a token for another model.

                    - `type: "available_on_other_model"`

                      default: available_on_other_model

                    - `token: string`

                      Opaque token that lets another model take over the turn. Send the request again with `model` set to a permitted fallback target of the model that refused, without `fallbacks`, and with `resumption` set to `{"type": "enabled", "token": "..."}`, using this value as the token. To continue the turn, end `messages` in all of the complete blocks of the turn. To start again, send none of them. The token expires 5 minutes after the refusal.

                  - `BetaResumptionUnavailable object`

                    This stop has no token.

                    - `type: "unavailable"`

                      default: unavailable

              - `BetaPauseStopDetails object`

                The server paused the turn. The caller continues it by sending the request again with the response's content at the end of `messages` in an `assistant` message. That request also sends the token, or disables `resumption`.

                - `type: "pause_turn"`

                  default: pause_turn

                - `resumption: BetaStopDetailsResumption`

                  Whether this stop has a token.

                  - `BetaResumptionAvailable object`

                    This stop has a token.

                    - `type: "available"`

                      default: available

                    - `token: string`

                      Opaque token that continues the turn. Send the request again with the response's content at the end of `messages` in an `assistant` message, and `resumption` set to `{"type": "enabled", "token": "..."}`, using this value as the token.

                      Store the token and send it back unchanged, within 24 hours. It can be far larger than the rest of the response, and its size and encoding can change.

                  - `BetaResumptionUnavailable object`

                    This stop has no token.

              - `BetaMaxTokensStopDetails object`

                The response reached `max_tokens`.

                - `type: "max_tokens"`

                  default: max_tokens

                - `resumption: BetaStopDetailsResumption`

                  Whether this stop has a token.

              - `BetaServerTimeoutStopDetails object`

                The response reached the server timeout.

                - `type: "server_timeout"`

                  default: server_timeout

                - `resumption: BetaStopDetailsResumption`

                  Whether this stop has a token.

              - `BetaEndTurnStopDetails object`

                The model reached a natural stopping point.

                - `type: "end_turn"`

                  default: end_turn

              - `BetaToolUseStopDetails object`

                The model called one or more tools.

                - `type: "tool_use"`

                  default: tool_use

              - `BetaStopSequenceStopDetails object`

                The model wrote a stop sequence.

                - `type: "stop_sequence"`

                  default: stop_sequence

              - `BetaCompactionStopDetails object`

                The server compacted the conversation.

                - `type: "compaction"`

                  default: compaction

              - `BetaModelContextWindowExceededStopDetails object`

                The turn filled the model's context window.

                - `type: "model_context_window_exceeded"`

                  default: model_context_window_exceeded

              - `BetaSchemaEnforcementFailedStopDetails object`

                The model's output didn't match your schema.

                - `type: "schema_enforcement_failed"`

                  default: schema_enforcement_failed

            - `stop_reason: BetaStopReason or null`

              The reason the response stopped.

              Possible values:

              * `"end_turn"`: The model reached a natural stopping point.
              * `"max_tokens"`: The response reached your `max_tokens` limit or the model's maximum.
              * `"stop_sequence"`: The model generated one of your `stop_sequences`.
              * `"tool_use"`: The model called one or more tools.
              * `"pause_turn"`: The API paused a long-running turn. To continue, send the response back as-is in another request.
              * `"refusal"`: Streaming classifiers intervened to handle a possible policy violation.
              * `"model_context_window_exceeded"`: The model reached its context window limit.
              * `"schema_enforcement_failed"`: The model's output didn't match the schema of your output format or strict tool. Discard the response, and don't run its tool calls.

              This value is null only in the `message_start` event of a streaming response.

              - `"end_turn"`

              - `"max_tokens"`

              - `"stop_sequence"`

              - `"tool_use"`

              - `"pause_turn"`

              - `"server_timeout"`

              - `"compaction"`

              - `"refusal"`

              - `"model_context_window_exceeded"`

              - `"schema_enforcement_failed"`

            - `stop_sequence: string or null`

              Which custom stop sequence was generated, if any.

              This value will be a non-null string if one of your custom stop sequences was generated.

            - `usage: BetaUsage`

              Billing and rate-limit usage.

              Anthropic's API bills and rate-limits by token counts, as tokens represent the underlying cost to our systems.

              Under the hood, the API transforms requests into a format suitable for the model. The model's output then goes through a parsing stage before becoming an API response. As a result, the token counts in `usage` will not match one-to-one with the exact visible content of an API request or response.

              For example, `output_tokens` will be non-zero, even for an empty string response from Claude.

              Total input tokens in a request is the summation of `input_tokens`, `cache_creation_input_tokens`, and `cache_read_input_tokens`.

              - `cache_creation: BetaCacheCreation or null`

                Breakdown of cached tokens by TTL

                - `ephemeral_1h_input_tokens: number`

                  The number of input tokens used to create the 1 hour cache entry.

                  default: 0, minimum: 0

                - `ephemeral_5m_input_tokens: number`

                  The number of input tokens used to create the 5 minute cache entry.

                  default: 0, minimum: 0

              - `cache_creation_input_tokens: number or null`

                The number of input tokens used to create the cache entry.

                minimum: 0

              - `cache_read_input_tokens: number or null`

                The number of input tokens read from the cache.

                minimum: 0

              - `fallback_credit: BetaFallbackCreditUsage or null`

                Outcome of the `fallback_credit_token` presented on this request.

                Present on every response to a non-batch request that carried a
                `fallback_credit_token`, in either redemption mode; absent otherwise (batch
                items accept and ignore the token and carry no outcome object).

                - `status: BetaFallbackCreditRedeemed or BetaFallbackCreditNotApplied`

                  Whether the fallback-credit reprice was applied to this response's billing.

                  A union discriminated on `type`. `redeemed`: the retry is billed as if
                  the conversation had been on the retry model all along — including when the
                  resulting shift is zero because there was nothing to move. `not_applied`:
                  no reprice was applied; the arm's `reason` says why.

                  - `BetaFallbackCreditRedeemed object`

                    The reprice was applied: the retry is billed as if the conversation
                    had been on the retry model all along.

                    - `type: "redeemed"`

                      default: redeemed

                  - `BetaFallbackCreditNotApplied object`

                    No reprice was applied; `reason` says why.

                    - `type: "not_applied"`

                      default: not_applied

                    - `reason: "body_mismatch" or "continuation_excluded" or "continuation_only" or 9 more`

                      Why the reprice was not applied.

                      A closed enum; additions to the redemption-check vocabulary arrive as
                      deliberate schema updates.

                      - `"body_mismatch"`

                      - `"continuation_excluded"`

                      - `"continuation_only"`

                      - `"expired"`

                      - `"invalid_target_model"`

                      - `"not_enabled"`

                      - `"reprice_unavailable"`

                      - `"temporarily_unavailable"`

                      - `"variant_fields_present"`

                      - `"wrong_organization"`

                      - `"wrong_platform"`

                      - `"wrong_workspace"`

                    - `remove_to_redeem: optional array of string or null`

                      Request fields to remove before retrying, so the retry can redeem this
                      token.

                      Present exactly when `reason` is `variant_fields_present` — never null,
                      never an empty array; absent otherwise. Fields are named only from your own request, and only after
                      the sealed variant hash matched. A served best-effort retry has already
                      been billed at normal price; nothing redeems retroactively, but a corrected
                      re-send inside the token's five-minute window can still redeem.

              - `inference_geo: string or null`

                The geographic region where inference was performed for this request.

              - `input_tokens: number`

                The number of input tokens which were used.

                minimum: 0

              - `iterations: BetaIterationsUsage or null`

                Per-iteration token usage breakdown.

                Each entry represents one sampling iteration, with its own input/output token counts and cache statistics, discriminated by `type`. For `message` entries (model sampling iterations, such as the turns of a server-side tool use loop), this allows you to:

                - Calculate the context window size from the last `message` entry
                - Understand token accumulation across server-side tool use loops

                A `compaction` entry reports the token usage of the compaction operation itself — the server-side request that summarizes the context being closed — NOT the size of the context that was compacted away, and its token counts can be much smaller than that closed context (for example, a compaction that closes a ~200k-token context can report only a few thousand tokens). Do not derive the context window size from a `compaction` entry, even when it is the last entry. A `compaction` entry's tokens are not included in the top-level `usage` fields. When an input-token trigger is in effect (the default — 150,000 tokens unless configured otherwise), each `compaction` entry closes a context that had reached at least that threshold, though the context can exceed it by the final iteration's output and tool results.

                - `BetaMessageIterationUsage object`

                  Token usage for a sampling iteration.

                  - `type: "message"`

                    Usage for a sampling iteration

                    default: message

                  - `cache_creation: BetaCacheCreation or null`

                    Breakdown of cached tokens by TTL

                  - `cache_creation_input_tokens: number`

                    The number of input tokens used to create the cache entry.

                    default: 0, minimum: 0

                  - `cache_read_input_tokens: number`

                    The number of input tokens read from the cache.

                    default: 0, minimum: 0

                  - `input_tokens: number`

                    The number of input tokens which were used.

                    minimum: 0

                  - `model: Model or null`

                    The model that will complete your prompt.

                    See [models](https://docs.anthropic.com/en/docs/models-overview) for additional details and options.

                  - `output_tokens: number`

                    The number of output tokens which were used.

                    minimum: 0

                - `BetaCompactionIterationUsage object`

                  Token usage for a compaction iteration.

                  - `type: "compaction"`

                    Usage for a compaction iteration

                    default: compaction

                  - `cache_creation: BetaCacheCreation or null`

                    Breakdown of cached tokens by TTL

                  - `cache_creation_input_tokens: number`

                    The number of input tokens used to create the cache entry.

                    default: 0, minimum: 0

                  - `cache_read_input_tokens: number`

                    The number of input tokens read from the cache.

                    default: 0, minimum: 0

                  - `input_tokens: number`

                    The number of input tokens which were used.

                    minimum: 0

                  - `output_tokens: number`

                    The number of output tokens which were used.

                    minimum: 0

                - `BetaAdvisorMessageIterationUsage object`

                  Token usage for an advisor sub-inference iteration.

                  - `type: "advisor_message"`

                    Usage for an advisor sub-inference iteration

                    default: advisor_message

                  - `cache_creation: BetaCacheCreation or null`

                    Breakdown of cached tokens by TTL

                  - `cache_creation_input_tokens: number`

                    The number of input tokens used to create the cache entry.

                    default: 0, minimum: 0

                  - `cache_read_input_tokens: number`

                    The number of input tokens read from the cache.

                    default: 0, minimum: 0

                  - `input_tokens: number`

                    The number of input tokens which were used.

                    minimum: 0

                  - `model: Model`

                    The model that will complete your prompt.

                    See [models](https://docs.anthropic.com/en/docs/models-overview) for additional details and options.

                  - `output_tokens: number`

                    The number of output tokens which were used.

                    minimum: 0

                - `BetaFallbackMessageIterationUsage object`

                  Token usage for the fallback-model attempt of a server-side fallback request.

                  The terminal entry of a fallback-served turn: when a fallback hop's
                  output is the returned message, the entry for the iteration that
                  completed it carries this type in place of `message`. A declined hop
                  and the serving hop's earlier tool-loop iterations produce `message`
                  entries. Whether a fallback model served the response is signalled by
                  the presence of this entry in `usage.iterations`.

                  - `type: "fallback_message"`

                    Usage for the fallback-model attempt that served the response

                    default: fallback_message

                  - `cache_creation: BetaCacheCreation or null`

                    Breakdown of cached tokens by TTL

                  - `cache_creation_input_tokens: number`

                    The number of input tokens used to create the cache entry.

                    default: 0, minimum: 0

                  - `cache_read_input_tokens: number`

                    The number of input tokens read from the cache.

                    default: 0, minimum: 0

                  - `input_tokens: number`

                    The number of input tokens which were used.

                    minimum: 0

                  - `model: Model`

                    The model that will complete your prompt.

                    See [models](https://docs.anthropic.com/en/docs/models-overview) for additional details and options.

                  - `output_tokens: number`

                    The number of output tokens which were used.

                    minimum: 0

              - `output_tokens: number`

                The number of output tokens which were used.

                minimum: 0

              - `output_tokens_details: BetaOutputTokensDetails or null`

                Breakdown of output tokens by category.

                `output_tokens` remains the inclusive, authoritative total used for billing.
                This object provides a read-only decomposition for observability — for example,
                how many of the billed output tokens were spent on internal reasoning that may
                have been summarized before being returned to you.

                - `thinking_tokens: number`

                  Number of output tokens the model generated as internal reasoning, including
                  the thinking-block delimiter tokens.

                  Reflects the raw reasoning the model produced, not the (possibly shorter)
                  summarized thinking text returned in the response body. It may differ from the model's exact
                  generation count by a small number of tokens. Always ≤ `output_tokens`;
                  `output_tokens - thinking_tokens` approximates the non-reasoning output.

                  default: 0, minimum: 0

              - `server_tool_use: BetaServerToolUsage or null`

                The number of server tool requests.

                - `web_fetch_requests: number`

                  The number of web fetch tool requests.

                  default: 0, minimum: 0

                - `web_search_requests: number`

                  The number of web search tool requests.

                  default: 0, minimum: 0

              - `service_tier: "standard" or "priority" or "batch" or null`

                If the request used the priority, standard, or batch tier.

                - `"standard"`

                - `"priority"`

                - `"batch"`

              - `speed: "standard" or "fast" or null`

                The inference speed mode used for this request.

                - `"standard"`

                - `"fast"`

            - `incomplete_content: optional array of BetaIncompleteContentBlock`

              The block that was left out of `content` because the response stopped before the block finished. `[]` when no block was left out or the block is not shown, and in `message_start`: a streaming client builds the list from the block that closes with `incomplete: true`. Do not send an item back in a request.

              - `BetaIncompleteTextBlock object`

                - `type: "incomplete_text"`

                  default: incomplete_text

                - `citations: array of BetaTextCitation or null`

                  - `BetaCitationCharLocation object`

                  - `BetaCitationPageLocation object`

                  - `BetaCitationContentBlockLocation object`

                  - `BetaCitationsWebSearchResultLocation object`

                  - `BetaCitationSearchResultLocation object`

                - `text: string`

              - `BetaIncompleteThinkingBlock object`

                - `type: "incomplete_thinking"`

                  default: incomplete_thinking

                - `thinking: string`

              - `BetaIncompleteToolUseBlock object`

                - `type: "incomplete_tool_use"`

                  default: incomplete_tool_use

                - `name: string`

                - `partial_json: string`

                  The input so far. It can be empty, and it can be invalid JSON.

                - `tool_use_id: string`

                - `toolset_name: string or null`

                - `caller: optional BetaToolUseCaller`

                  Which party invoked the tool call: the model directly, or a server tool on its behalf.

                  - `BetaDirectCaller object`

                    Tool invocation directly from the model.

                  - `BetaServerToolCaller object`

                    Tool invocation generated by a server-side tool.

                  - `BetaServerToolCaller20260120 object`

              - `BetaIncompleteServerToolUseBlock object`

                - `type: "incomplete_server_tool_use"`

                  default: incomplete_server_tool_use

                - `name: string`

                - `partial_json: string`

                  The input so far. It can be empty, and it can be invalid JSON.

                - `tool_use_id: string`

                - `caller: optional BetaToolUseCaller`

                  Which party invoked the tool call: the model directly, or a server tool on its behalf.

              - `BetaIncompleteMCPToolUseBlock object`

                - `type: "incomplete_mcp_tool_use"`

                  default: incomplete_mcp_tool_use

                - `name: string`

                - `partial_json: string`

                  The input so far. It can be empty, and it can be invalid JSON.

                - `server_name: string`

                - `tool_use_id: string`

            - `input_transformations: optional array of BetaInputTransformation or null`

              Changes the API made to the request's input before showing it to the model,
              and blocks that failed a binding check but were left unchanged: one entry per
              block, in request order. Two entry types today. `thinking_dropped` — a
              `thinking`, `redacted_thinking` or `connector_text` block from the request's
              `messages` that was removed from the prompt instead of being shown to the
              model because it failed a binding check. `thinking_mismatch_allowed` — a
              `thinking` or `redacted_thinking` block that failed the conversation check
              (the conversation before it differs from the one it was created in, or it
              carries no record of one on a model that requires it) and was shown to the
              model all the same, because that check is not enforced for this request.
              More entry types may be added over time; ignore types you do not recognize.

              Requires `anthropic-beta: thinking-binding-controls-2026-08-01`. With this
              header, models that support extended thinking always return this array, even
              if it's empty (`[]`). Without the header, the API can still remove blocks but
              won't report them. Removed blocks don't count toward `usage.input_tokens`;
              blocks left in place do. When streaming, the array arrives in `message_start`.
              If a `message_delta` event sends the array again, use the last copy. After a
              mid-stream server-side model fallback, that copy lists the entries for the
              model that served the response.

              - `BetaThinkingDroppedInputTransformation object`

                - `type: "thinking_dropped"`

                  Always `thinking_dropped` for this entry type.

                  default: thinking_dropped

                - `path: string`

                  Where the removed block was in your request, as `messages.{i}.content.{j}`:
                  `i` indexes the `messages` array you sent and `j` that message's `content`
                  array — the same form error messages use.

                - `reason: "model_binding_mismatch" or "prefix_binding_mismatch" or "organization_binding_mismatch" or "end_user_binding_mismatch"`

                  Which binding check removed the block: `model_binding_mismatch` — it was
                  created by a model whose reasoning the requested model may not read;
                  `prefix_binding_mismatch` — the conversation before it differs from the
                  conversation it was created in (the rest of that turn's consecutive thinking
                  blocks are removed with it, each with this reason);
                  `organization_binding_mismatch` — it was created under a different
                  organization (an Anthropic organization, AWS account or Google Cloud project)
                  and this organization is not one of its additional organizations;
                  `end_user_binding_mismatch` — it was created for a different end user, or
                  was removed by the consumer-organization binding. A block that would fail
                  several checks reports one reason, in this order of precedence:
                  `organization_binding_mismatch`, `end_user_binding_mismatch`,
                  `model_binding_mismatch`, `prefix_binding_mismatch`.

                  - `"model_binding_mismatch"`

                  - `"prefix_binding_mismatch"`

                  - `"organization_binding_mismatch"`

                  - `"end_user_binding_mismatch"`

              - `BetaThinkingMismatchAllowedInputTransformation object`

                - `type: "thinking_mismatch_allowed"`

                  Always `thinking_mismatch_allowed` for this entry type.

                  default: thinking_mismatch_allowed

                - `path: string`

                  Where the block is in your request, as `messages.{i}.content.{j}`:
                  `i` indexes the `messages` array you sent and `j` that message's `content`
                  array — the same form error messages use.

                - `reason: "model_binding_mismatch" or "prefix_binding_mismatch" or "organization_binding_mismatch" or "end_user_binding_mismatch"`

                  Which binding check the block failed; the block was shown to the model all
                  the same. Always `prefix_binding_mismatch` today — the conversation before
                  the block differs from the conversation it was created in, or the block
                  carries no record of one on a model that requires it. Were the check
                  enforced for this request, the block would have been removed or the request
                  rejected (`thinking.block_binding.prefix_mismatch_behavior`). A removal also
                  takes the rest of that turn's consecutive thinking blocks, whereas here each
                  block is checked on its own, so `thinking_mismatch_allowed` entries are a
                  lower bound on what enforcement would remove.

                  - `"model_binding_mismatch"`

                  - `"prefix_binding_mismatch"`

                  - `"organization_binding_mismatch"`

                  - `"end_user_binding_mismatch"`

      - `content_unavailable_reason: BetaComplianceReviewContentUnavailableReason or null`

        Why `content` is null. Null when `content` is set. New types can appear, so accept a type that you don't know.

        - `BetaComplianceReviewContentNotCaptured object`

          No copy of the message was stored.

          - `type: "not_captured"`

        - `BetaComplianceReviewStoredCopyUnavailable object`

          A copy of the message was stored and can't be returned.

          - `type: "stored_copy_unavailable"`

      - `message_id: string`

        The ID of the message, such as `msg_...`.

      - `model: string or null`

        The model that the call named. Null when none was recorded.

  - `item_id: string`

    The ID of the item. For a message, its own ID, such as `msg_...`.

  - `organization_id: string`

    The UUID of the organization that the item belongs to. For a message, the organization that sent it.

  - `read_reason: BetaComplianceReviewReadReason`

    Why the item is readable. New types can appear, so accept a type that you don't know.

    - `BetaComplianceReviewSafeguardsReason object`

      Anthropic flagged the item for your organization to review.

      - `type: "safeguards_review"`

  - `user_profile_id: string or null`

    The ID of the user profile that the item was attributed to (`uprof_...`). Null when none was recorded.

  - `workspace_id: string or null`

    The ID of the workspace (`wrkspc_...`). Null when the item isn't attributed to a workspace.

## Example

```bash
curl https://api.anthropic.com/v1/compliance/review/items/$ITEM_ID \
    -H 'anthropic-version: 2026-10-21' \
    -H "Authorization: Bearer $ANTHROPIC_API_KEY"
```

### Response (200)

```json
{
  "actor": {
    "email_address": "email_address",
    "type": "user_actor",
    "user_id": "user_id"
  },
  "content_expires_at": "2019-12-27T18:11:19.117Z",
  "created_at": "2019-12-27T18:11:19.117Z",
  "details": {
    "content": {
      "request": {
        "foo": "bar"
      },
      "response": {
        "id": "msg_013Zva2CMHLNnXjNJJKqJ2EF",
        "container": {
          "id": "container_011CpZohnwH4vuy7gazohgSP",
          "expires_at": "2019-12-27T18:11:19.117Z",
          "skills": [
            {
              "skill_id": "pdf",
              "type": "anthropic",
              "version": "latest"
            }
          ]
        },
        "content": [
          {
            "citations": null,
            "text": "Hi! My name is Claude.",
            "type": "text"
          }
        ],
        "context_management": {
          "applied_edits": [
            {
              "cleared_input_tokens": 0,
              "cleared_tool_uses": 0,
              "type": "clear_tool_uses_20250919"
            }
          ]
        },
        "diagnostics": null,
        "model": "claude-opus-5-5",
        "role": "assistant",
        "stop_details": null,
        "stop_reason": "end_turn",
        "stop_sequence": null,
        "type": "message",
        "usage": {
          "cache_creation": {
            "ephemeral_1h_input_tokens": 0,
            "ephemeral_5m_input_tokens": 0
          },
          "cache_creation_input_tokens": 2051,
          "cache_read_input_tokens": 2051,
          "fallback_credit": {
            "status": {
              "type": "redeemed"
            }
          },
          "inference_geo": "global",
          "input_tokens": 2095,
          "iterations": [
            {
              "cache_creation": {
                "ephemeral_1h_input_tokens": 0,
                "ephemeral_5m_input_tokens": 0
              },
              "cache_creation_input_tokens": 0,
              "cache_read_input_tokens": 0,
              "input_tokens": 0,
              "model": "claude-opus-5-6",
              "output_tokens": 0,
              "type": "message"
            }
          ],
          "output_tokens": 503,
          "output_tokens_details": {
            "thinking_tokens": 0
          },
          "server_tool_use": {
            "web_fetch_requests": 2,
            "web_search_requests": 0
          },
          "service_tier": "standard",
          "speed": "standard"
        },
        "incomplete_content": [
          {
            "citations": [
              {
                "cited_text": "The grass is green. The sky is blue.",
                "document_index": 0,
                "document_title": "My Document",
                "end_char_index": 36,
                "file_id": "file_011CNha8iCJcU1wXNR6q4V8w",
                "start_char_index": 0,
                "type": "char_location"
              }
            ],
            "text": "text",
            "type": "incomplete_text"
          }
        ],
        "input_transformations": []
      },
      "type": "create_message"
    },
    "content_unavailable_reason": {
      "type": "not_captured"
    },
    "message_id": "message_id",
    "model": "model",
    "type": "message"
  },
  "item_id": "item_id",
  "organization_id": "organization_id",
  "read_reason": {
    "type": "safeguards_review"
  },
  "type": "compliance_review_item",
  "user_profile_id": "user_profile_id",
  "workspace_id": "workspace_id"
}
```

## Example (Claude Platform on AWS)

```bash
curl https://aws-external-anthropic.$AWS_REGION.api.aws/v1/compliance/review/items/$ITEM_ID \
    -H 'anthropic-version: 2026-10-21' \
    --aws-sigv4 "aws:amz:$AWS_REGION:aws-external-anthropic" \
    --user "$AWS_ACCESS_KEY_ID:$AWS_SECRET_ACCESS_KEY" \
    -H "x-amz-security-token: $AWS_SESSION_TOKEN" \
    -H "anthropic-workspace-id: $ANTHROPIC_AWS_WORKSPACE_ID"
```

## Example (Google Cloud, Anthropic managed)

```bash
curl https://claude.googleapis.com/v1/projects/$ANTHROPIC_GOOGLE_CLOUD_PROJECT/locations/global/claudeOrganization/invoke/v1/compliance/review/items/$ITEM_ID \
    -H 'anthropic-version: 2026-10-21' \
    -H "Authorization: Bearer $(gcloud auth application-default print-access-token)"
```