---
title: Get Review Notice
url: https://platform.claude.com/docs/en/api/beta/compliance/review/notices/retrieve
---

# Get Review Notice

**GET** `/v1/compliance/review/notices/{notice_id}`

Read one review notice.

A notice that the API key can't list returns the same 404 as a notice that doesn't exist.

An Admin API key with the `read:compliance_review_cases` scope can call this endpoint.

## Path parameters

- `notice_id: string`

  The ID of the notice (`rvn_...`).

## Headers

- `"anthropic-version": optional string`

  The version of the Claude API you want to use.

  Read more about versioning and our version history [here](https://platform.claude.com/docs/en/api/versioning?sdk=http).

- `"anthropic-beta": optional array of AnthropicBeta`

  Optional header to specify the beta version(s) you want to use.

  - `string`

  - `"computer-use-2024-10-22"`

  - `"computer-use-2025-01-24"`

  - `"output-128k-2025-02-19"`

  - `"mcp-client-2025-04-04"`

  - `"mcp-client-2025-11-20"`

  - `"dev-full-thinking-2025-05-14"`

  - `"interleaved-thinking-2025-05-14"`

  - `"code-execution-2025-05-22"`

  - `"context-1m-2025-08-07"`

  - `"context-management-2025-06-27"`

  - `"model-context-window-exceeded-2025-08-26"`

  - `"fast-mode-2026-02-01"`

  - `"output-300k-2026-03-24"`

  - `"user-profiles-2026-03-24"`

  - `"user-profiles-2026-08-18"`

  - `"user-profiles-2026-09-04"`

  - `"advisor-tool-2026-03-01"`

  - `"managed-agents-2026-04-01"`

  - `"dreaming-2026-04-21"`

  - `"thinking-token-count-2026-05-13"`

  - `"server-side-fallback-2026-06-01"`

  - `"server-side-fallback-2026-07-01"`

  - `"fallback-credit-2026-06-01"`

  - `"fallback-credit-2026-07-01"`

  - `"agent-memory-2026-07-22"`

  - `"mid-conversation-tool-changes-2026-07-01"`

  - `"compact-2026-01-12"`

  - `"computer-use-2025-11-24"`

  - `"mcp-tunnels-2026-06-22"`

  - `"structured-outputs-2025-11-13"`

  - `"task-budgets-2026-03-13"`

  - `"thinking-display-updates-2026-08-18"`

  - `"mid-conversation-output-config-2026-07-01"`

  - `"thinking-binding-controls-2026-08-01"`

  - `"mid-conversation-system-clear-at-2026-08-21"`

  - `"compact-2026-09-04"`

  - `"inline-tools-2026-09-15"`

  - `"mcp-client-2026-09-15"`

  - `"ce-plugins-2026-09-01"`

  - `"spend-limit-reads-2026-09-26"`

  - `"telemetry-destinations-2026-08-11"`

  - `"webhooks-2026-10-07"`

  - `"admin-user-sign-out-2026-10-08"`

  - `"message-threads-2026-08-12"`

  - `"analytics-usage-cost-2026-08-24"`

  - `"experimental-claude-tag-2026-10-21"`

  - `"admin-ip-allowlist-2026-10-22"`

  - `"ce-claude-code-managed-settings-2026-10-06"`

  - `"ce-connectors-2026-09-16"`

  - `"ce-project-tags-2026-10-09"`

  - `"efs-2026-10-01"`

  - `"google-managed-data-controls-2026-09-01"`

  - `"mcp-client-2026-11-21"`

  - `"platform-efs-attestation-2026-11-05"`

  - `"resumption-2026-10-08"`

  - `"thinking-display-titles-2026-12-01"`

  - `"user-profiles-billing-2026-10-01"`

## Returns

- `BetaComplianceReviewNotice object`

  A message from Anthropic to an organization about its review cases or about the organization as a whole, such as a request to respond by a date, a warning, or a question. A notice doesn't change after Anthropic sends it.

  - `type: "compliance_review_notice"`

    The object type, always `compliance_review_notice`.

  - `id: string`

    The unique ID of the notice (`rvn_...`).

  - `case_ids: array of string`

    The IDs of the cases that the notice is about (`rvc_...`). Empty when the notice is about the whole organization.

  - `created_at: string`

    When Anthropic sent the notice.

    format: date-time

  - `kind: BetaComplianceReviewNoticeKind`

    What kind of notice this is.

    - `BetaComplianceReviewNoticeKindResponseRequested object`

      Anthropic asks you to respond to the cases in the notice's `case_ids`.

      - `type: "response_requested"`

    - `BetaComplianceReviewNoticeKindWarning object`

      Anthropic warns the organization. If the notice needs an answer, its `message` explains how to reply.

      - `type: "warning"`

    - `BetaComplianceReviewNoticeKindQuestion object`

      Anthropic asks the organization a question. The notice's `message` explains how to reply.

      - `type: "question"`

    - `BetaComplianceReviewNoticeKindActionTaken object`

      Anthropic took an action, such as a suspension. If the notice needs an answer, its `message` explains how to reply.

      - `type: "action_taken"`

      - `action: BetaComplianceReviewNoticeAction`

        The action that Anthropic took.

        - `BetaComplianceReviewWarningLetterAction object`

          Anthropic emailed the organization a warning.

          - `type: "warning_letter"`

        - `BetaComplianceReviewOrganizationBannedAction object`

          Anthropic suspended the whole organization.

          - `type: "organization_banned"`

        - `BetaComplianceReviewOtherAction object`

          Only the notice's `message` names the action.

          - `type: "other"`

  - `message: string`

    The text of the notice.

  - `organization_id: string`

    The UUID of the organization that the notice is for.

  - `respond_by: string or null`

    The time by which Anthropic asks for an answer. Null when there is no deadline. Missing it changes nothing on a case, and the time to respond to a case can end before it.

    format: date-time

## Example

```bash
curl https://api.anthropic.com/v1/compliance/review/notices/$NOTICE_ID \
    -H 'anthropic-version: 2026-10-21' \
    -H "Authorization: Bearer $ANTHROPIC_API_KEY"
```

### Response (200)

```json
{
  "id": "id",
  "case_ids": [
    "string"
  ],
  "created_at": "2019-12-27T18:11:19.117Z",
  "kind": {
    "type": "response_requested"
  },
  "message": "message",
  "organization_id": "organization_id",
  "respond_by": "2019-12-27T18:11:19.117Z",
  "type": "compliance_review_notice"
}
```