---
title: Get Service Account
url: https://platform.claude.com/docs/en/api/beta/organization/service_accounts/retrieve
---

# Get Service Account

**GET** `/v1/organizations/service_accounts/{service_account_id}`

**Requires an OAuth access token with the `org:admin` scope**, from `ant auth login --scope org:admin` or a workload identity federation rule; Admin API keys are not accepted. See [Manage WIF with the Admin API](https://platform.claude.com/docs/en/manage-claude/wif-admin-api?sdk=http).

Retrieve a service account by its ID (`svac_...`).

## Path parameters

- `service_account_id: string`

  ID of the service account.

## Headers

- `"anthropic-version": optional string`

  The version of the Claude API you want to use.

  Read more about versioning and our version history [here](https://platform.claude.com/docs/en/api/versioning?sdk=http).

- `"anthropic-beta": optional array of AnthropicBeta`

  Optional header to specify the beta version(s) you want to use.

  - `string`

  - `"computer-use-2024-10-22"`

  - `"computer-use-2025-01-24"`

  - `"output-128k-2025-02-19"`

  - `"mcp-client-2025-04-04"`

  - `"mcp-client-2025-11-20"`

  - `"dev-full-thinking-2025-05-14"`

  - `"interleaved-thinking-2025-05-14"`

  - `"code-execution-2025-05-22"`

  - `"context-1m-2025-08-07"`

  - `"context-management-2025-06-27"`

  - `"model-context-window-exceeded-2025-08-26"`

  - `"fast-mode-2026-02-01"`

  - `"output-300k-2026-03-24"`

  - `"user-profiles-2026-03-24"`

  - `"user-profiles-2026-08-18"`

  - `"user-profiles-2026-09-04"`

  - `"advisor-tool-2026-03-01"`

  - `"managed-agents-2026-04-01"`

  - `"dreaming-2026-04-21"`

  - `"thinking-token-count-2026-05-13"`

  - `"server-side-fallback-2026-06-01"`

  - `"server-side-fallback-2026-07-01"`

  - `"fallback-credit-2026-06-01"`

  - `"fallback-credit-2026-07-01"`

  - `"agent-memory-2026-07-22"`

  - `"mid-conversation-tool-changes-2026-07-01"`

  - `"compact-2026-01-12"`

  - `"computer-use-2025-11-24"`

  - `"mcp-tunnels-2026-06-22"`

  - `"structured-outputs-2025-11-13"`

  - `"task-budgets-2026-03-13"`

  - `"thinking-display-updates-2026-08-18"`

  - `"mid-conversation-output-config-2026-07-01"`

  - `"thinking-binding-controls-2026-08-01"`

  - `"mid-conversation-system-clear-at-2026-08-21"`

  - `"compact-2026-09-04"`

  - `"inline-tools-2026-09-15"`

  - `"mcp-client-2026-09-15"`

  - `"ce-plugins-2026-09-01"`

  - `"spend-limit-reads-2026-09-26"`

  - `"telemetry-destinations-2026-08-11"`

  - `"webhooks-2026-10-07"`

  - `"admin-user-sign-out-2026-10-08"`

  - `"message-threads-2026-08-12"`

  - `"analytics-usage-cost-2026-08-24"`

  - `"experimental-claude-tag-2026-10-21"`

  - `"admin-ip-allowlist-2026-10-22"`

  - `"ce-claude-code-managed-settings-2026-10-06"`

  - `"ce-connectors-2026-09-16"`

  - `"ce-project-tags-2026-10-09"`

  - `"efs-2026-10-01"`

  - `"google-managed-data-controls-2026-09-01"`

  - `"mcp-client-2026-11-21"`

  - `"platform-efs-attestation-2026-11-05"`

  - `"resumption-2026-10-08"`

  - `"thinking-display-titles-2026-12-01"`

  - `"user-profiles-billing-2026-10-01"`

## Returns

- `BetaServiceAccount object`

  Named non-human identity within the caller's organization.

  A service account is a pure identity: name + org. Authorization lives on
  whatever references it (federation rules).

  - `type: "service_account"`

    default: service_account

  - `id: string`

    Tagged ID of the service account.

  - `archived_at: string or null`

    If set, this service account is archived.

    format: date-time

  - `archived_by_actor_id: string or null`

    Tagged ID (`user_`/`svac_`) of the actor that archived this service account.

  - `created_at: string`

    When this service account was created.

    format: date-time

  - `created_by_actor_id: string or null`

    Tagged ID (`user_`/`svac_`) of the actor that created this service account.

  - `description: string or null`

    Optional free-text description.

  - `name: string`

    Admin-chosen slug identifier.

  - `organization_role: "admin" or "developer"`

    Org-level role. A token with `org:admin` scope can do only what the service account's roles allow. Rules granting `org:admin` are managed in the Console.

    - `"admin"`

    - `"developer"`

  - `updated_at: string`

    When this service account was last updated.

    format: date-time

  - `updated_by_actor_id: string or null`

    Tagged ID (`user_`/`svac_`) of the actor that last updated this service account.

## Example

```bash
curl https://api.anthropic.com/v1/organizations/service_accounts/$SERVICE_ACCOUNT_ID \
    -H 'anthropic-version: 2026-10-21' \
    -H "Authorization: Bearer $ANTHROPIC_API_KEY"
```

### Response (200)

```json
{
  "id": "svac_01SDCCSbTxrXDpWc1phhtcfK",
  "archived_at": "2019-12-27T18:11:19.117Z",
  "archived_by_actor_id": "archived_by_actor_id",
  "created_at": "2024-10-30T23:58:27.427722Z",
  "created_by_actor_id": "created_by_actor_id",
  "description": "description",
  "name": "ci-deploy-bot",
  "organization_role": "admin",
  "type": "service_account",
  "updated_at": "2024-10-30T23:58:27.427722Z",
  "updated_by_actor_id": "updated_by_actor_id"
}
```