---
title: Get Service Account Workspace Member
url: https://platform.claude.com/docs/en/api/beta/organization/workspaces/service_accounts/retrieve
---

# Get Service Account Workspace Member

**GET** `/v1/organizations/workspaces/{workspace_id}/service_accounts/{service_account_id}`

**Requires an OAuth access token with the `org:admin` scope**, from `ant auth login --scope org:admin` or a workload identity federation rule; Admin API keys are not accepted. See [Manage WIF with the Admin API](https://platform.claude.com/docs/en/manage-claude/wif-admin-api?sdk=http).

Retrieve a service account's membership in a workspace.

Returns the membership record, including the service account's
`workspace_role` in this workspace. Archived workspaces return 400. For
the default workspace, returns the implicit (`implicit: true`)
membership when no explicit membership exists; an explicitly added
membership is returned with its assigned role. An archived service
account returns 404.

## Path parameters

- `workspace_id: string`

  ID of the workspace.

- `service_account_id: string`

  ID of the service account.

## Headers

- `"anthropic-version": optional string`

  The version of the Claude API you want to use.

  Read more about versioning and our version history [here](https://platform.claude.com/docs/en/api/versioning?sdk=http).

- `"anthropic-beta": optional array of AnthropicBeta`

  Optional header to specify the beta version(s) you want to use.

  - `string`

  - `"computer-use-2024-10-22"`

  - `"computer-use-2025-01-24"`

  - `"output-128k-2025-02-19"`

  - `"mcp-client-2025-04-04"`

  - `"mcp-client-2025-11-20"`

  - `"dev-full-thinking-2025-05-14"`

  - `"interleaved-thinking-2025-05-14"`

  - `"code-execution-2025-05-22"`

  - `"context-1m-2025-08-07"`

  - `"context-management-2025-06-27"`

  - `"model-context-window-exceeded-2025-08-26"`

  - `"fast-mode-2026-02-01"`

  - `"output-300k-2026-03-24"`

  - `"user-profiles-2026-03-24"`

  - `"user-profiles-2026-08-18"`

  - `"user-profiles-2026-09-04"`

  - `"advisor-tool-2026-03-01"`

  - `"managed-agents-2026-04-01"`

  - `"dreaming-2026-04-21"`

  - `"thinking-token-count-2026-05-13"`

  - `"server-side-fallback-2026-06-01"`

  - `"server-side-fallback-2026-07-01"`

  - `"fallback-credit-2026-06-01"`

  - `"fallback-credit-2026-07-01"`

  - `"agent-memory-2026-07-22"`

  - `"mid-conversation-tool-changes-2026-07-01"`

  - `"compact-2026-01-12"`

  - `"computer-use-2025-11-24"`

  - `"mcp-tunnels-2026-06-22"`

  - `"structured-outputs-2025-11-13"`

  - `"task-budgets-2026-03-13"`

  - `"thinking-display-updates-2026-08-18"`

  - `"mid-conversation-output-config-2026-07-01"`

  - `"thinking-binding-controls-2026-08-01"`

  - `"mid-conversation-system-clear-at-2026-08-21"`

  - `"compact-2026-09-04"`

  - `"inline-tools-2026-09-15"`

  - `"mcp-client-2026-09-15"`

  - `"ce-plugins-2026-09-01"`

  - `"spend-limit-reads-2026-09-26"`

  - `"telemetry-destinations-2026-08-11"`

  - `"webhooks-2026-10-07"`

  - `"admin-user-sign-out-2026-10-08"`

  - `"message-threads-2026-08-12"`

  - `"analytics-usage-cost-2026-08-24"`

  - `"experimental-claude-tag-2026-10-21"`

  - `"admin-ip-allowlist-2026-10-22"`

  - `"ce-claude-code-managed-settings-2026-10-06"`

  - `"ce-connectors-2026-09-16"`

  - `"ce-project-tags-2026-10-09"`

  - `"efs-2026-10-01"`

  - `"google-managed-data-controls-2026-09-01"`

  - `"mcp-client-2026-11-21"`

  - `"platform-efs-attestation-2026-11-05"`

  - `"resumption-2026-10-08"`

  - `"thinking-display-titles-2026-12-01"`

  - `"user-profiles-billing-2026-10-01"`

## Returns

- `BetaServiceAccountWorkspaceMember object`

  - `type: "service_account_workspace_member"`

    default: service_account_workspace_member

  - `created_by_actor_id: string or null`

    Tagged ID (`user_...`/`svac_...`) of the actor who created this membership.

  - `implicit: boolean or null`

    True when this is the implicit default-workspace membership every service account has when no explicit membership exists. Implicit memberships have role `workspace_user` and cannot be removed.

  - `service_account_id: string`

    Tagged service account ID (`svac_...`).

  - `workspace_id: string`

    Tagged workspace ID (`wrkspc_...`).

  - `workspace_role: BetaWorkspaceRole`

    Role of the service account in this workspace. Service accounts cannot hold the `workspace_billing` role.

    - `"workspace_admin"`

    - `"workspace_billing"`

    - `"workspace_developer"`

    - `"workspace_restricted_developer"`

    - `"workspace_user"`

## Example

```bash
curl https://api.anthropic.com/v1/organizations/workspaces/$WORKSPACE_ID/service_accounts/$SERVICE_ACCOUNT_ID \
    -H 'anthropic-version: 2026-10-21' \
    -H "Authorization: Bearer $ANTHROPIC_API_KEY"
```

### Response (200)

```json
{
  "created_by_actor_id": "created_by_actor_id",
  "implicit": true,
  "service_account_id": "service_account_id",
  "type": "service_account_workspace_member",
  "workspace_id": "workspace_id",
  "workspace_role": "workspace_admin"
}
```