---
title: Get Session (Amazon Bedrock)
url: https://platform.claude.com/docs/en/api/beta/bedrock/sessions/retrieve
---

# Get Session (Amazon Bedrock)

**GET** `/anthropic/v1/sessions/{session_id}`

Get Session

## Path parameters

- `session_id: string`

  Unique identifier of the session to retrieve.

## Headers

- `"anthropic-version": optional string`

  The version of the Claude API you want to use.

  Read more about versioning and our version history [here](https://platform.claude.com/docs/en/api/versioning?sdk=http).

- `"anthropic-beta": optional array of AnthropicBeta`

  This endpoint is in beta: requests must send `managed-agents-2026-04-01` in this header.

  - `string`

  - `"computer-use-2024-10-22"`

  - `"computer-use-2025-01-24"`

  - `"output-128k-2025-02-19"`

  - `"mcp-client-2025-04-04"`

  - `"mcp-client-2025-11-20"`

  - `"dev-full-thinking-2025-05-14"`

  - `"interleaved-thinking-2025-05-14"`

  - `"code-execution-2025-05-22"`

  - `"context-1m-2025-08-07"`

  - `"context-management-2025-06-27"`

  - `"model-context-window-exceeded-2025-08-26"`

  - `"fast-mode-2026-02-01"`

  - `"output-300k-2026-03-24"`

  - `"user-profiles-2026-03-24"`

  - `"user-profiles-2026-08-18"`

  - `"user-profiles-2026-09-04"`

  - `"advisor-tool-2026-03-01"`

  - `"managed-agents-2026-04-01"`

  - `"dreaming-2026-04-21"`

  - `"thinking-token-count-2026-05-13"`

  - `"server-side-fallback-2026-06-01"`

  - `"server-side-fallback-2026-07-01"`

  - `"fallback-credit-2026-06-01"`

  - `"fallback-credit-2026-07-01"`

  - `"agent-memory-2026-07-22"`

  - `"mid-conversation-tool-changes-2026-07-01"`

  - `"compact-2026-01-12"`

  - `"computer-use-2025-11-24"`

  - `"mcp-tunnels-2026-06-22"`

  - `"structured-outputs-2025-11-13"`

  - `"task-budgets-2026-03-13"`

  - `"thinking-display-updates-2026-08-18"`

  - `"mid-conversation-output-config-2026-07-01"`

  - `"thinking-binding-controls-2026-08-01"`

  - `"mid-conversation-system-clear-at-2026-08-21"`

  - `"compact-2026-09-04"`

  - `"inline-tools-2026-09-15"`

  - `"mcp-client-2026-09-15"`

  - `"ce-plugins-2026-09-01"`

  - `"spend-limit-reads-2026-09-26"`

  - `"telemetry-destinations-2026-08-11"`

  - `"webhooks-2026-10-07"`

  - `"admin-user-sign-out-2026-10-08"`

  - `"message-threads-2026-08-12"`

  - `"analytics-usage-cost-2026-08-24"`

  - `"experimental-claude-tag-2026-10-21"`

  - `"admin-ip-allowlist-2026-10-22"`

  - `"ce-claude-code-managed-settings-2026-10-06"`

  - `"ce-connectors-2026-09-16"`

  - `"ce-project-tags-2026-10-09"`

  - `"efs-2026-10-01"`

  - `"google-managed-data-controls-2026-09-01"`

  - `"mcp-client-2026-11-21"`

  - `"platform-efs-attestation-2026-11-05"`

  - `"resumption-2026-10-08"`

  - `"thinking-display-titles-2026-12-01"`

  - `"user-profiles-billing-2026-10-01"`

## Returns

- `BetaManagedAgentsBedrockSession object`

  A Managed Agents `session` on Amazon Bedrock.

  - `type: "session"`

  - `id: string`

    Unique identifier of the session.

    maxLength: 64, pattern: ^sesn_(local_)?01[1-9A-HJ-NP-Za-km-z]{22,}$

  - `agent: BetaManagedAgentsBedrockSessionAgent`

    The session's copy of its agent.

    - `type: "agent"`

    - `id: string`

      Unique identifier of the agent.

    - `description: string or null`

      Description of what the agent does. Null if unset.

    - `mcp_servers: array of BetaManagedAgentsGatewayMCPServer`

      MCP servers the agent connects to.

      - `BetaManagedAgentsAWSAgentCoreGatewayMCPServer object`

        MCP server connection through an Amazon Bedrock AgentCore gateway as returned in API responses.

        - `type: "aws_agentcore_gateway"`

        - `gateway_arn: string`

          ARN of the gateway.

        - `name: string`

          Unique name of this server, referenced by mcp_toolset configurations.

    - `model: BetaManagedAgentsModelConfig`

      Model the agent uses.

      - `id: BetaManagedAgentsModel`

        The model that will power your agent.

        See [models](https://docs.anthropic.com/en/docs/models-overview) for additional details and options.

        - `"claude-opus-5-6"`

          Powerful intelligence for coding, knowledge work, and long-running agents

        - `"claude-sonnet-5-6"`

          Efficient model for coding and agents

        - `"claude-fable-5-2"`

          Built for the most ambitious work in coding, enterprise workflows, and the sciences

        - `"claude-haiku-5-5"`

          Fastest model for high-volume, real-time tasks

        - `"claude-sonnet-5-5"`

          Efficient model for coding and agents

        - `"claude-opus-5-5"`

          Powerful intelligence for coding, knowledge work, and long-running agents

        - `"claude-fable-5-1"`

          Frontier intelligence for ambitious tasks across coding, scientific discovery, and enterprise workflows

        - `"claude-sonnet-5"`

          Efficient model for coding and agents

        - `"claude-fable-5"`

          Next generation of intelligence for the hardest knowledge work and coding problems

        - `"claude-opus-5"`

          Powerful intelligence for long-running agents and coding

        - `"claude-opus-4-8"`

          Powerful intelligence for long-running agents and coding

        - `"claude-opus-4-7"`

          Powerful intelligence for long-running agents and coding

        - `"claude-opus-4-6"`

          Powerful intelligence for long-running agents and coding

        - `"claude-sonnet-4-6"`

          Best combination of speed and intelligence

        - `"claude-haiku-4-5"`

        - `"claude-haiku-4-5-20251001"`

        - `"claude-opus-4-5"`

          **Deprecated**: Will reach end-of-life on January 22, 2027. Please migrate to claude-opus-5-5. Visit https://docs.anthropic.com/en/docs/resources/model-deprecations for more information.

          Powerful intelligence for long-running agents and coding

        - `"claude-opus-4-5-20251101"`

          **Deprecated**: Will reach end-of-life on January 22, 2027. Please migrate to claude-opus-5-5. Visit https://docs.anthropic.com/en/docs/resources/model-deprecations for more information.

          Powerful intelligence for long-running agents and coding

        - `string`

      - `effort: optional BetaManagedAgentsEffortLow or BetaManagedAgentsEffortMedium or BetaManagedAgentsEffortHigh or 2 more`

        How hard Claude works on each inference call. One of `low`, `medium`, `high`, `xhigh`, `max`. Always present; resolved to the per-model default at save time when not supplied.

        - `BetaManagedAgentsEffortLow object`

          Low effort. Favors latency over reasoning depth.

          - `type: "low"`

        - `BetaManagedAgentsEffortMedium object`

          Medium effort. Balances latency and reasoning depth.

          - `type: "medium"`

        - `BetaManagedAgentsEffortHigh object`

          High effort. Favors reasoning depth.

          - `type: "high"`

        - `BetaManagedAgentsEffortXHigh object`

          Extra-high effort. Not all models accept this level.

          - `type: "xhigh"`

        - `BetaManagedAgentsEffortMax object`

          Maximum effort. Favors reasoning depth over latency.

          - `type: "max"`

      - `inference_geo: optional string`

        Geographic region for model inference. When unset, requests fall through to the workspace's default_inference_geo.

      - `speed: optional "standard" or "fast"`

        Inference speed mode. `fast` provides significantly faster output token generation at premium pricing. Defaults to `standard`. Not all models support `fast`; invalid combinations are rejected at create time.

        - `"standard"`

        - `"fast"`

    - `multiagent: BetaManagedAgentsBedrockSessionMultiagent or null`

      Resolved multiagent orchestration configuration. Null when the agent is single-threaded.

      - `BetaManagedAgentsBedrockSessionMultiagentCoordinator object`

        Resolved coordinator topology with full agent definitions for each roster member.

        - `type: "coordinator"`

        - `agents: array of BetaManagedAgentsBedrockSessionRosterEntry`

          Full `agent` definitions the coordinator may spawn as session threads.

          - `BetaManagedAgentsBedrockSessionThreadAgent object`

            Resolved `agent` definition for a single `session_thread` on Amazon Bedrock. Snapshot of the agent at thread creation time. The multiagent roster is not repeated here; read it from the session's `agent`.

            - `type: "agent"`

            - `id: string`

              Unique identifier of the agent.

            - `description: string or null`

              Description of what the agent does. Null if unset.

            - `mcp_servers: array of BetaManagedAgentsGatewayMCPServer`

              MCP servers the agent connects to.

              - `BetaManagedAgentsAWSAgentCoreGatewayMCPServer object`

                MCP server connection through an Amazon Bedrock AgentCore gateway as returned in API responses.

            - `model: BetaManagedAgentsModelConfig`

              Model the agent uses.

            - `name: string`

              Human-readable name of the agent.

            - `skills: array of BetaManagedAgentsSandboxSkill`

              Folders of skills available to the agent, with `{session_id}` filled in.

              - `BetaManagedAgentsSandboxPathSkill object`

                A folder in the session's sandbox that contains skills, as returned in API responses.

                - `type: "sandbox_path"`

                - `path: string`

                  Absolute path of the folder.

              - `BetaManagedAgentsS3MountSkill object`

                An S3 folder that contains skills, as returned in API responses.

                - `type: "s3_mount"`

                - `mount_path: string`

                  Where the folder is mounted in the sandbox.

                - `region: string`

                  AWS Region of the bucket.

                - `s3_uri: string`

                  The S3 folder, with exactly one trailing `/`. `{session_id}` is returned as written.

            - `system: string or null`

              System prompt. Null if unset.

            - `tools: array of BetaManagedAgentsBedrockAgentTool`

              Tool configurations available to the agent.

              - `BetaManagedAgentsAgentToolset20260401 object`

                - `type: "agent_toolset_20260401"`

                - `configs: array of BetaManagedAgentsAgentToolConfig`

                  - `BetaManagedAgentsBashToolConfig object`

                    Configuration for the bash tool.

                    - `type: "bash"`

                    - `enabled: boolean`

                    - `name: "bash"`

                    - `permission_policy: BetaManagedAgentsAlwaysAllowPolicy or BetaManagedAgentsAlwaysAskPolicy or BetaManagedAgentsAutoPolicy`

                      Permission policy for tool execution.

                      - `BetaManagedAgentsAlwaysAllowPolicy object`

                        Tool calls are automatically approved without user confirmation.

                        - `type: "always_allow"`

                      - `BetaManagedAgentsAlwaysAskPolicy object`

                        Tool calls require user confirmation before execution.

                        - `type: "always_ask"`

                      - `BetaManagedAgentsAutoPolicy object`

                        The server decides each tool call individually: it judges, from the tool, its input, and the session content so far, whether the call is safe to execute or high-risk, and evaluates it to allow when judged safe and to deny when judged high-risk. A call the server cannot reach a judgement on evaluates to ask, or for some causes to deny, for example when the organization is out of credits or has reached a spend limit.

                        - `type: "auto"`

                  - `BetaManagedAgentsEditToolConfig object`

                    Configuration for the edit tool.

                    - `type: "edit"`

                    - `enabled: boolean`

                    - `name: "edit"`

                    - `permission_policy: BetaManagedAgentsAlwaysAllowPolicy or BetaManagedAgentsAlwaysAskPolicy or BetaManagedAgentsAutoPolicy`

                      Permission policy for tool execution.

                      - `BetaManagedAgentsAlwaysAllowPolicy object`

                        Tool calls are automatically approved without user confirmation.

                      - `BetaManagedAgentsAlwaysAskPolicy object`

                        Tool calls require user confirmation before execution.

                      - `BetaManagedAgentsAutoPolicy object`

                        The server decides each tool call individually: it judges, from the tool, its input, and the session content so far, whether the call is safe to execute or high-risk, and evaluates it to allow when judged safe and to deny when judged high-risk. A call the server cannot reach a judgement on evaluates to ask, or for some causes to deny, for example when the organization is out of credits or has reached a spend limit.

                  - `BetaManagedAgentsReadToolConfig object`

                    Configuration for the read tool.

                    - `type: "read"`

                    - `enabled: boolean`

                    - `name: "read"`

                    - `permission_policy: BetaManagedAgentsAlwaysAllowPolicy or BetaManagedAgentsAlwaysAskPolicy or BetaManagedAgentsAutoPolicy`

                      Permission policy for tool execution.

                      - `BetaManagedAgentsAlwaysAllowPolicy object`

                        Tool calls are automatically approved without user confirmation.

                      - `BetaManagedAgentsAlwaysAskPolicy object`

                        Tool calls require user confirmation before execution.

                      - `BetaManagedAgentsAutoPolicy object`

                        The server decides each tool call individually: it judges, from the tool, its input, and the session content so far, whether the call is safe to execute or high-risk, and evaluates it to allow when judged safe and to deny when judged high-risk. A call the server cannot reach a judgement on evaluates to ask, or for some causes to deny, for example when the organization is out of credits or has reached a spend limit.

                  - `BetaManagedAgentsWriteToolConfig object`

                    Configuration for the write tool.

                    - `type: "write"`

                    - `enabled: boolean`

                    - `name: "write"`

                    - `permission_policy: BetaManagedAgentsAlwaysAllowPolicy or BetaManagedAgentsAlwaysAskPolicy or BetaManagedAgentsAutoPolicy`

                      Permission policy for tool execution.

                      - `BetaManagedAgentsAlwaysAllowPolicy object`

                        Tool calls are automatically approved without user confirmation.

                      - `BetaManagedAgentsAlwaysAskPolicy object`

                        Tool calls require user confirmation before execution.

                      - `BetaManagedAgentsAutoPolicy object`

                        The server decides each tool call individually: it judges, from the tool, its input, and the session content so far, whether the call is safe to execute or high-risk, and evaluates it to allow when judged safe and to deny when judged high-risk. A call the server cannot reach a judgement on evaluates to ask, or for some causes to deny, for example when the organization is out of credits or has reached a spend limit.

                  - `BetaManagedAgentsGlobToolConfig object`

                    Configuration for the glob tool.

                    - `type: "glob"`

                    - `enabled: boolean`

                    - `name: "glob"`

                    - `permission_policy: BetaManagedAgentsAlwaysAllowPolicy or BetaManagedAgentsAlwaysAskPolicy or BetaManagedAgentsAutoPolicy`

                      Permission policy for tool execution.

                      - `BetaManagedAgentsAlwaysAllowPolicy object`

                        Tool calls are automatically approved without user confirmation.

                      - `BetaManagedAgentsAlwaysAskPolicy object`

                        Tool calls require user confirmation before execution.

                      - `BetaManagedAgentsAutoPolicy object`

                        The server decides each tool call individually: it judges, from the tool, its input, and the session content so far, whether the call is safe to execute or high-risk, and evaluates it to allow when judged safe and to deny when judged high-risk. A call the server cannot reach a judgement on evaluates to ask, or for some causes to deny, for example when the organization is out of credits or has reached a spend limit.

                  - `BetaManagedAgentsGrepToolConfig object`

                    Configuration for the grep tool.

                    - `type: "grep"`

                    - `enabled: boolean`

                    - `name: "grep"`

                    - `permission_policy: BetaManagedAgentsAlwaysAllowPolicy or BetaManagedAgentsAlwaysAskPolicy or BetaManagedAgentsAutoPolicy`

                      Permission policy for tool execution.

                      - `BetaManagedAgentsAlwaysAllowPolicy object`

                        Tool calls are automatically approved without user confirmation.

                      - `BetaManagedAgentsAlwaysAskPolicy object`

                        Tool calls require user confirmation before execution.

                      - `BetaManagedAgentsAutoPolicy object`

                        The server decides each tool call individually: it judges, from the tool, its input, and the session content so far, whether the call is safe to execute or high-risk, and evaluates it to allow when judged safe and to deny when judged high-risk. A call the server cannot reach a judgement on evaluates to ask, or for some causes to deny, for example when the organization is out of credits or has reached a spend limit.

                  - `BetaManagedAgentsWebFetchToolConfig object`

                    Configuration for the web_fetch tool.

                    - `type: "web_fetch"`

                    - `enabled: boolean`

                    - `name: "web_fetch"`

                    - `permission_policy: BetaManagedAgentsAlwaysAllowPolicy or BetaManagedAgentsAlwaysAskPolicy or BetaManagedAgentsAutoPolicy`

                      Permission policy for tool execution.

                      - `BetaManagedAgentsAlwaysAllowPolicy object`

                        Tool calls are automatically approved without user confirmation.

                      - `BetaManagedAgentsAlwaysAskPolicy object`

                        Tool calls require user confirmation before execution.

                      - `BetaManagedAgentsAutoPolicy object`

                        The server decides each tool call individually: it judges, from the tool, its input, and the session content so far, whether the call is safe to execute or high-risk, and evaluates it to allow when judged safe and to deny when judged high-risk. A call the server cannot reach a judgement on evaluates to ask, or for some causes to deny, for example when the organization is out of credits or has reached a spend limit.

                    - `url_sources: BetaManagedAgentsWebFetchURLSources or null`

                      Which sources contribute URLs the tool may fetch, always in the object form. Null when not set, which allows every source.

                      - `client_tool_results: BetaManagedAgentsWebFetchURLSourceToolFilter or null`

                        Which custom tools' results contribute URLs that may be fetched. Null when not set, which allows every custom tool's results.

                        - `BetaManagedAgentsWebFetchURLSourceAll object`

                          Every URL from this source may be fetched. This is the default.

                          - `type: "all"`

                        - `BetaManagedAgentsWebFetchURLSourceNone object`

                          This source contributes no URLs that may be fetched.

                          - `type: "none"`

                        - `BetaManagedAgentsWebFetchURLSourceOnly object`

                          Only the named tools' results contribute URLs that may be fetched.

                          - `type: "only"`

                          - `tools: array of BetaManagedAgentsWebFetchURLSourceToolReference`

                            The tools whose results contribute. Between 1 and 128 entries, each with a different name. An empty list is rejected; use "none" to allow no tool's results.

                            - `type: "tool_reference"`

                              Must be "tool_reference".

                            - `name: string`

                              Name of the tool. Compared exactly, so upper and lower case letters are different.

                              minLength: 1, maxLength: 128

                        - `BetaManagedAgentsWebFetchURLSourceExcept object`

                          Every tool's results contribute URLs that may be fetched, except the named tools' results.

                          - `type: "except"`

                          - `tools: array of BetaManagedAgentsWebFetchURLSourceToolReference`

                            The tools whose results do not contribute. Between 1 and 128 entries, each with a different name. An empty list is rejected; use "all" to leave out no tool's results.

                            - `type: "tool_reference"`

                              Must be "tool_reference".

                            - `name: string`

                              Name of the tool. Compared exactly, so upper and lower case letters are different.

                              minLength: 1, maxLength: 128

                      - `server_tool_results: BetaManagedAgentsWebFetchURLSourceToolFilter or null`

                        Which of the web_search and web_fetch tools' results contribute URLs that may be fetched. Null when not set, which allows both.

                      - `user_input: BetaManagedAgentsWebFetchURLSourceUserInput or null`

                        Whether URLs in the text of user messages may be fetched. Null when not set, which allows them.

                        - `BetaManagedAgentsWebFetchURLSourceAll object`

                          Every URL from this source may be fetched. This is the default.

                        - `BetaManagedAgentsWebFetchURLSourceNone object`

                          This source contributes no URLs that may be fetched.

                    - `allowed_domains: optional array of string`

                    - `blocked_domains: optional array of string`

                    - `max_content_tokens: optional number or null`

                      format: int32

                  - `BetaManagedAgentsWebSearchToolConfig object`

                    Configuration for the web_search tool.

                    - `type: "web_search"`

                    - `enabled: boolean`

                    - `name: "web_search"`

                    - `permission_policy: BetaManagedAgentsAlwaysAllowPolicy or BetaManagedAgentsAlwaysAskPolicy or BetaManagedAgentsAutoPolicy`

                      Permission policy for tool execution.

                      - `BetaManagedAgentsAlwaysAllowPolicy object`

                        Tool calls are automatically approved without user confirmation.

                      - `BetaManagedAgentsAlwaysAskPolicy object`

                        Tool calls require user confirmation before execution.

                      - `BetaManagedAgentsAutoPolicy object`

                        The server decides each tool call individually: it judges, from the tool, its input, and the session content so far, whether the call is safe to execute or high-risk, and evaluates it to allow when judged safe and to deny when judged high-risk. A call the server cannot reach a judgement on evaluates to ask, or for some causes to deny, for example when the organization is out of credits or has reached a spend limit.

                    - `allowed_domains: optional array of string`

                    - `blocked_domains: optional array of string`

                    - `user_location: optional BetaManagedAgentsUserLocation or null`

                      Approximate user location for search result localization.

                      - `type: "approximate"`

                        Location precision. Only "approximate" is supported.

                      - `city: optional string or null`

                        City name.

                        minLength: 1, maxLength: 255

                      - `country: optional string or null`

                        Two-letter ISO 3166-1 country code, uppercase.

                        pattern: ^[A-Z]{2}$

                      - `region: optional string or null`

                        Region or state name.

                        minLength: 1, maxLength: 255

                      - `timezone: optional string or null`

                        IANA timezone identifier, e.g. "America/Los_Angeles".

                        minLength: 1, maxLength: 255

                - `default_config: BetaManagedAgentsAgentToolsetDefaultConfig`

                  Resolved default configuration for agent tools.

                  - `enabled: boolean`

                  - `permission_policy: BetaManagedAgentsAlwaysAllowPolicy or BetaManagedAgentsAlwaysAskPolicy or BetaManagedAgentsAutoPolicy`

                    Permission policy for tool execution.

                    - `BetaManagedAgentsAlwaysAllowPolicy object`

                      Tool calls are automatically approved without user confirmation.

                    - `BetaManagedAgentsAlwaysAskPolicy object`

                      Tool calls require user confirmation before execution.

                    - `BetaManagedAgentsAutoPolicy object`

                      The server decides each tool call individually: it judges, from the tool, its input, and the session content so far, whether the call is safe to execute or high-risk, and evaluates it to allow when judged safe and to deny when judged high-risk. A call the server cannot reach a judgement on evaluates to ask, or for some causes to deny, for example when the organization is out of credits or has reached a spend limit.

              - `BetaManagedAgentsMCPToolset object`

                - `type: "mcp_toolset"`

                - `configs: array of BetaManagedAgentsMCPToolConfig`

                  - `enabled: boolean`

                  - `name: string`

                  - `permission_policy: BetaManagedAgentsAlwaysAllowPolicy or BetaManagedAgentsAlwaysAskPolicy or BetaManagedAgentsAutoPolicy`

                    Permission policy for tool execution.

                    - `BetaManagedAgentsAlwaysAllowPolicy object`

                      Tool calls are automatically approved without user confirmation.

                    - `BetaManagedAgentsAlwaysAskPolicy object`

                      Tool calls require user confirmation before execution.

                    - `BetaManagedAgentsAutoPolicy object`

                      The server decides each tool call individually: it judges, from the tool, its input, and the session content so far, whether the call is safe to execute or high-risk, and evaluates it to allow when judged safe and to deny when judged high-risk. A call the server cannot reach a judgement on evaluates to ask, or for some causes to deny, for example when the organization is out of credits or has reached a spend limit.

                - `default_config: BetaManagedAgentsMCPToolsetDefaultConfig`

                  Resolved default configuration for all tools from an MCP server.

                  - `enabled: boolean`

                  - `permission_policy: BetaManagedAgentsAlwaysAllowPolicy or BetaManagedAgentsAlwaysAskPolicy or BetaManagedAgentsAutoPolicy`

                    Permission policy for tool execution.

                    - `BetaManagedAgentsAlwaysAllowPolicy object`

                      Tool calls are automatically approved without user confirmation.

                    - `BetaManagedAgentsAlwaysAskPolicy object`

                      Tool calls require user confirmation before execution.

                    - `BetaManagedAgentsAutoPolicy object`

                      The server decides each tool call individually: it judges, from the tool, its input, and the session content so far, whether the call is safe to execute or high-risk, and evaluates it to allow when judged safe and to deny when judged high-risk. A call the server cannot reach a judgement on evaluates to ask, or for some causes to deny, for example when the organization is out of credits or has reached a spend limit.

                - `mcp_server_name: string`

              - `BetaManagedAgentsCustomTool object`

                A custom tool as returned in API responses.

                - `type: "custom"`

                - `description: string`

                - `input_schema: BetaManagedAgentsCustomToolInputSchema`

                  JSON Schema for custom tool input parameters.

                  - `type: "object"`

                  - `properties: optional map[unknown] or null`

                  - `required: optional array of string or null`

                - `name: string`

                - `permission_policy: optional BetaManagedAgentsAlwaysAllowPolicy or BetaManagedAgentsAlwaysAskPolicy or BetaManagedAgentsAutoPolicy`

                  Permission policy for this tool. Can be absent when none was set, which means always_allow.

                  - `BetaManagedAgentsAlwaysAllowPolicy object`

                    Tool calls are automatically approved without user confirmation.

                  - `BetaManagedAgentsAlwaysAskPolicy object`

                    Tool calls require user confirmation before execution.

                  - `BetaManagedAgentsAutoPolicy object`

                    The server decides each tool call individually: it judges, from the tool, its input, and the session content so far, whether the call is safe to execute or high-risk, and evaluates it to allow when judged safe and to deny when judged high-risk. A call the server cannot reach a judgement on evaluates to ask, or for some causes to deny, for example when the organization is out of credits or has reached a spend limit.

              - `BetaManagedAgentsMemoryToolset20261030 object`

                The memory toolset of an agent, with every default filled in.

                - `type: "memory_toolset_20261030"`

                - `configs: array of BetaManagedAgentsMemoryToolConfig`

                  The entries the request sent, in its order. Empty if it sent none.

                  - `type: BetaManagedAgentsMemoryToolName`

                    The same value as `name`.

                    - `"memory_list"`

                    - `"memory_read"`

                    - `"memory_search"`

                    - `"memory_write"`

                    - `"memory_str_replace"`

                    - `"memory_append"`

                    - `"memory_delete"`

                  - `enabled: boolean`

                  - `name: BetaManagedAgentsMemoryToolName`

                    Memory tool identifier. `memory_list`, `memory_read` and `memory_search` read. `memory_write`, `memory_str_replace`, `memory_append` and `memory_delete` write.

                  - `permission_policy: BetaManagedAgentsAlwaysAllowPolicy or BetaManagedAgentsAlwaysAskPolicy or BetaManagedAgentsAutoPolicy`

                    Permission policy for tool execution.

                    - `BetaManagedAgentsAlwaysAllowPolicy object`

                      Tool calls are automatically approved without user confirmation.

                    - `BetaManagedAgentsAlwaysAskPolicy object`

                      Tool calls require user confirmation before execution.

                    - `BetaManagedAgentsAutoPolicy object`

                      The server decides each tool call individually: it judges, from the tool, its input, and the session content so far, whether the call is safe to execute or high-risk, and evaluates it to allow when judged safe and to deny when judged high-risk. A call the server cannot reach a judgement on evaluates to ask, or for some causes to deny, for example when the organization is out of credits or has reached a spend limit.

                - `default_config: BetaManagedAgentsAgentToolsetDefaultConfig`

                  Resolved default configuration for agent tools.

            - `version: number`

              Version of the agent the snapshot was taken from.

              format: int32

    - `name: string`

      Human-readable name of the agent.

    - `skills: array of BetaManagedAgentsSandboxSkill`

      Folders of skills available to the agent, with `{session_id}` filled in.

      - `BetaManagedAgentsSandboxPathSkill object`

        A folder in the session's sandbox that contains skills, as returned in API responses.

      - `BetaManagedAgentsS3MountSkill object`

        An S3 folder that contains skills, as returned in API responses.

    - `system: string or null`

      System prompt. Null if unset.

    - `tools: array of BetaManagedAgentsBedrockAgentTool`

      Tool configurations available to the agent.

      - `BetaManagedAgentsAgentToolset20260401 object`

      - `BetaManagedAgentsMCPToolset object`

      - `BetaManagedAgentsCustomTool object`

        A custom tool as returned in API responses.

      - `BetaManagedAgentsMemoryToolset20261030 object`

        The memory toolset of an agent, with every default filled in.

    - `version: number`

      Version of the agent the session was created from.

      format: int32

  - `archived_at: string or null`

    When the session was archived. Null if not archived.

    format: date-time

  - `budget: BetaManagedAgentsBudgetLimit or null`

    The session's enforced spend ceiling, or null when no budget is set. The field can also be absent: read that as no budget.

    - `type: "limit"`

    - `max_list_cost: BetaMonetaryAmount`

      Maximum list cost the session may accrue. List price is used regardless of any negotiated discount, so the cap fires at or before the actual charge.

      - `amount: string`

        Amount in minor units of the currency, as an integer decimal string with no leading zeros: "2500" is $25.00 and "50" is fifty cents. A string rather than a number so no float rounding is ever applied.

        maxLength: 19, pattern: ^(0|[1-9]\d*)$

      - `currency: BetaCurrency`

        Uppercase ISO-4217 currency code. `USD` is the only currency currently supported; the accepted set is closed and grows only when a new currency is priced.

  - `created_at: string`

    When the session was created.

    format: date-time

  - `created_by: BetaManagedAgentsCallerIdentity or null`

    The caller that created the session. Null when no creator was recorded.

    - `BetaManagedAgentsPersonActor object`

      A person who signed in through an identity provider.

      - `type: "person_actor"`

      - `issuer: string`

        The person's identity provider.

        maxLength: 512

      - `subject: string`

        The person's subject at that identity provider.

        maxLength: 1024

    - `BetaManagedAgentsRoleActor object`

      An IAM role.

      - `type: "role_actor"`

      - `arn: string`

        The IAM role's ARN.

        maxLength: 768

      - `role_id: string`

        The IAM role's unique ID.

        maxLength: 128

    - `BetaManagedAgentsIAMUserActor object`

      An IAM user.

      - `type: "iam_user_actor"`

      - `arn: string`

        The IAM user's ARN at the time of the request. Renaming the user changes its ARN and not its ID.

        maxLength: 768

      - `iam_user_id: string`

        The IAM user's unique ID.

        maxLength: 128

    - `BetaManagedAgentsRootUserActor object`

      The root user of an AWS account.

      - `type: "root_user_actor"`

      - `arn: string`

        The root user's ARN.

        maxLength: 768

  - `environment_id: string`

    ARN of the sandbox where the session's built-in tools run.

  - `metadata: map[string]`

    Arbitrary key-value metadata.

  - `outcome_evaluations: array of BetaManagedAgentsOutcomeEvaluationResource`

    Per-outcome evaluation state. Amazon Bedrock does not support outcomes, so the list is empty unless the session already holds one.

    - `type: "outcome_evaluation"`

    - `completed_at: string or null`

      When the outcome reached a terminal result. Null while `pending`/`running`/`evaluating`.

      format: date-time

    - `description: string`

      What the agent should produce.

    - `explanation: string or null`

      Grader's verdict text from the most recent evaluation. For `satisfied`, explains why criteria are met; for `needs_revision` (intermediate), what's missing; for `failed`, why unrecoverable.

    - `iteration: number`

      0-indexed revision cycle the outcome is currently on.

      format: int32

    - `outcome_id: string`

      Server-generated outc_ ID for this outcome.

    - `result: string`

      Current evaluation state. `pending` before the agent begins work; `running` while producing or revising; `evaluating` while the grader scores; `satisfied`/`max_iterations_reached`/`failed`/`interrupted` are terminal.

  - `resource_arn: string or null`

    ARN of the session itself, not of an IAM role. It never changes. Null for a session that was created without one.

    maxLength: 512

  - `resources: array of BetaManagedAgentsBedrockSessionResource`

    Resources of the session's sandbox. They cannot be changed after the session is created.

    - `BetaManagedAgentsBedrockMemoryStoreResource object`

      A memory store attached to an agent session on Amazon Bedrock. `name` and `description` are copied from the memory store when the session is created.

      - `type: "memory_store"`

      - `id: string`

        Unique identifier of the resource.

        pattern: ^sesrsc_(local_)?01[1-9A-HJ-NP-Za-km-z]{22}$

      - `access: "read_write" or "read_only"`

        Access mode for the store. `read_write` if the request didn't set it.

        - `"read_write"`

        - `"read_only"`

      - `created_at: string`

        When the resource was created.

        format: date-time

      - `description: string`

        Description of the memory store when the session was created. Empty string when the store has none.

      - `instructions: string or null`

        Per-attachment guidance for the agent on how to use this store. Null if unset.

      - `memory_store_id: string`

        ID of the attached memory store (`memstore_...`).

      - `name: string`

        Display name of the memory store when the session was created.

      - `updated_at: string`

        When the resource was last updated.

        format: date-time

    - `BetaManagedAgentsS3MountResource object`

      An S3 folder mounted into the session's sandbox.

      - `type: "s3_mount"`

      - `id: string`

        Unique identifier of the resource.

        pattern: ^sesrsc_(local_)?01[1-9A-HJ-NP-Za-km-z]{22}$

      - `created_at: string`

        When the resource was created.

        format: date-time

      - `description: string or null`

        What the folder holds. Null if unset.

      - `instructions: string or null`

        How the agent should use the folder. Null if unset.

      - `is_output: boolean`

        Whether the agent writes finished work here.

      - `mount_as: "read_write" or "read_only"`

        The mode the folder is mounted in each time the sandbox starts, as set when the session was created. It does not report the folder's current mode.

        - `"read_write"`

        - `"read_only"`

      - `mount_path: string`

        Where the folder is mounted in the sandbox.

      - `region: string`

        AWS Region of the bucket.

      - `s3_uri: string`

        The S3 folder, with `{session_id}` filled in and exactly one trailing `/`.

      - `updated_at: string`

        When the resource was last updated.

        format: date-time

    - `BetaManagedAgentsS3ObjectResource object`

      One S3 object copied into the session's sandbox.

      - `type: "s3_object"`

      - `id: string`

        Unique identifier of the resource.

        pattern: ^sesrsc_(local_)?01[1-9A-HJ-NP-Za-km-z]{22}$

      - `created_at: string`

        When the resource was created.

        format: date-time

      - `description: string or null`

        What the file holds. Null if unset.

      - `instructions: string or null`

        How the agent should use the file. Null if unset.

      - `mount_path: string`

        Full path of the copied file in the sandbox.

      - `region: string`

        AWS Region of the bucket.

      - `s3_uri: string`

        The S3 object, with `{session_id}` filled in.

      - `updated_at: string`

        When the resource was last updated.

        format: date-time

    - `BetaManagedAgentsSandboxPathResource object`

      A folder or file that the session's sandbox already holds.

      - `type: "sandbox_path"`

      - `id: string`

        Unique identifier of the resource.

        pattern: ^sesrsc_(local_)?01[1-9A-HJ-NP-Za-km-z]{22}$

      - `created_at: string`

        When the resource was created.

        format: date-time

      - `description: string or null`

        What the path holds. Null if unset.

      - `instructions: string or null`

        How the agent should use the path. Null if unset.

      - `is_output: boolean`

        Whether the agent writes finished work here.

      - `path: string`

        Absolute path of the folder or file.

      - `updated_at: string`

        When the resource was last updated.

        format: date-time

  - `stats: BetaManagedAgentsSessionStats`

    Timing statistics for the session.

    - `active_seconds: optional number`

      Cumulative time in seconds the session spent in `running` status. Excludes idle time.

      format: double

    - `duration_seconds: optional number`

      Elapsed time since session creation in seconds. For terminated sessions, frozen at the final update.

      format: double

  - `status: "rescheduling" or "running" or "idle" or "terminated"`

    Current status of the session.

    - `"rescheduling"`

      Transient error occurred, retrying automatically.

    - `"running"`

      Agent is actively executing.

    - `"idle"`

      Agent is waiting for input, including user messages or tool confirmations. Sessions start in idle.

    - `"terminated"`

      Session has ended, either due to an error or completion.

  - `title: string or null`

    Human-readable session title. Null until set.

  - `updated_at: string`

    When the session was last updated.

    format: date-time

  - `usage: BetaManagedAgentsSessionUsage`

    Cumulative token usage for the session.

    - `active_seconds: optional number`

      Cumulative time in seconds during which the session had at least one thread in running status. Overlapping activity from concurrent threads is counted once, unlike `stats.active_seconds`, which sums each thread's own active time. This is the duration the session's runtime cost is priced on.

      format: double

    - `cache_creation: optional BetaManagedAgentsCacheCreationUsage`

      Tokens used to create prompt cache entries, broken down by cache TTL.

      - `ephemeral_1h_input_tokens: optional number`

        Tokens used to create 1-hour ephemeral cache entries.

        format: int64

      - `ephemeral_5m_input_tokens: optional number`

        Tokens used to create 5-minute ephemeral cache entries.

        format: int64

    - `cache_read_input_tokens: optional number`

      Total tokens read from prompt cache.

      format: int64

    - `input_tokens: optional number`

      Total input tokens consumed across all turns.

      format: int64

    - `list_cost: optional BetaMonetaryAmount or null`

      Cumulative list cost of the session across all turns, priced at public list rates. Absent until cost tracking is available for the session.

    - `output_tokens: optional number`

      Total output tokens generated across all turns.

      format: int64

    - `server_tool_use: optional BetaManagedAgentsServerToolUsage or null`

      Cumulative server-executed tool usage across all turns. Absent until server-tool tracking is available for the session.

      - `web_fetch_requests: optional number`

        Number of server-executed web fetch requests.

        format: int32

      - `web_search_requests: optional number`

        Number of server-executed web search requests.

        format: int32

  - `working_directory: string`

    Absolute path in the sandbox where the session's built-in tools start.

  - `execution_identity: optional BetaManagedAgentsBedrockExecutionIdentity or null`

    The IAM role that the session runs as, as an object: `{"type": "aws_role", "role_arn": "<role ARN>"}`. The role is set when the session is created and does not change. It is not the execution role of the sandbox that `environment_id` names. This field is null only for a session that was stored with no role, which no request can create.

    - `BetaManagedAgentsAWSRoleExecutionIdentity object`

      An AWS IAM role principal as returned in API responses.

      - `type: "aws_role"`

      - `role_arn: string`

        The IAM role's ARN.

## Example

```bash
curl https://bedrock.$AWS_REGION.amazonaws.com/anthropic/v1/sessions/$SESSION_ID \
    -H 'anthropic-version: 2026-10-21' \
    -H 'anthropic-beta: managed-agents-2026-04-01' \
    --aws-sigv4 "aws:amz:$AWS_REGION:bedrock" \
    --user "$AWS_ACCESS_KEY_ID:$AWS_SECRET_ACCESS_KEY" \
    -H "x-amz-security-token: $AWS_SESSION_TOKEN"
```

### Response (200)

```json
{
  "id": "sesn_011CZkZAtmR3yMPDzynEDxu7",
  "agent": {
    "id": "agent_011CZkYpogX7uDKUyvBTophP",
    "description": "A general-purpose starter agent.",
    "mcp_servers": [],
    "model": {
      "id": "us.anthropic.claude-sonnet-5-5",
      "effort": {
        "type": "low"
      },
      "inference_geo": "inference_geo",
      "speed": "standard"
    },
    "multiagent": null,
    "name": "My First Agent",
    "skills": [
      {
        "path": "/opt/company-skills",
        "type": "sandbox_path"
      }
    ],
    "system": "You are a general-purpose agent that can research, write code, run commands, and use connected tools to complete the user's task end to end.",
    "tools": [
      {
        "configs": [],
        "default_config": {
          "enabled": true,
          "permission_policy": {
            "type": "always_ask"
          }
        },
        "type": "agent_toolset_20260401"
      }
    ],
    "type": "agent",
    "version": 1
  },
  "archived_at": null,
  "budget": null,
  "created_at": "2026-03-15T10:00:00Z",
  "created_by": {
    "arn": "arn:aws:iam::111122223333:role/ExampleRole",
    "role_id": "AROAEXAMPLEID",
    "type": "role_actor"
  },
  "environment_id": "arn:aws:bedrock-agentcore:us-east-1:111122223333:runtime/example-sandbox-a1b2c3d4e5",
  "metadata": {
    "foo": "bar"
  },
  "outcome_evaluations": [],
  "resource_arn": null,
  "resources": [
    {
      "id": "sesrsc_011CZkZB2nPq8yVxKdE4wQ1b",
      "created_at": "2026-03-15T10:00:00Z",
      "description": "The finished claim report",
      "instructions": null,
      "is_output": true,
      "mount_as": "read_write",
      "mount_path": "/mnt/outputs",
      "region": "us-east-1",
      "s3_uri": "s3://acme-agents/outputs/sesn_011CZkZAtmR3yMPDzynEDxu7/",
      "type": "s3_mount",
      "updated_at": "2026-03-15T10:00:00Z"
    }
  ],
  "stats": {
    "active_seconds": 0,
    "duration_seconds": 0
  },
  "status": "idle",
  "title": "Claim 2291",
  "type": "session",
  "updated_at": "2026-03-15T10:00:00Z",
  "usage": {
    "active_seconds": 0,
    "cache_creation": {
      "ephemeral_1h_input_tokens": 0,
      "ephemeral_5m_input_tokens": 0
    },
    "cache_read_input_tokens": 0,
    "input_tokens": 0,
    "list_cost": {
      "amount": "2500",
      "currency": "USD"
    },
    "output_tokens": 0,
    "server_tool_use": {
      "web_fetch_requests": 0,
      "web_search_requests": 3
    }
  },
  "working_directory": "/mnt/workspace",
  "execution_identity": {
    "role_arn": "arn:aws:iam::111122223333:role/ExampleRole",
    "type": "aws_role"
  }
}
```