---
title: Get Session
url: https://platform.claude.com/docs/en/api/beta/sessions/retrieve
---

# Get Session

See the [Amazon Bedrock version](/docs/en/api/http/beta/bedrock/sessions/retrieve.md) of this page.

**GET** `/v1/sessions/{session_id}`

Get Session

## Path parameters

- `session_id: string`

## Headers

- `"anthropic-version": optional string`

  The version of the Claude API you want to use.

  Read more about versioning and our version history [here](https://platform.claude.com/docs/en/api/versioning?sdk=http).

- `"anthropic-beta": optional array of AnthropicBeta`

  This endpoint is in beta: requests must send `managed-agents-2026-04-01` in this header.

  - `string`

  - `"computer-use-2024-10-22"`

  - `"computer-use-2025-01-24"`

  - `"output-128k-2025-02-19"`

  - `"mcp-client-2025-04-04"`

  - `"mcp-client-2025-11-20"`

  - `"dev-full-thinking-2025-05-14"`

  - `"interleaved-thinking-2025-05-14"`

  - `"code-execution-2025-05-22"`

  - `"context-1m-2025-08-07"`

  - `"context-management-2025-06-27"`

  - `"model-context-window-exceeded-2025-08-26"`

  - `"fast-mode-2026-02-01"`

  - `"output-300k-2026-03-24"`

  - `"user-profiles-2026-03-24"`

  - `"user-profiles-2026-08-18"`

  - `"user-profiles-2026-09-04"`

  - `"advisor-tool-2026-03-01"`

  - `"managed-agents-2026-04-01"`

  - `"dreaming-2026-04-21"`

  - `"thinking-token-count-2026-05-13"`

  - `"server-side-fallback-2026-06-01"`

  - `"server-side-fallback-2026-07-01"`

  - `"fallback-credit-2026-06-01"`

  - `"fallback-credit-2026-07-01"`

  - `"agent-memory-2026-07-22"`

  - `"mid-conversation-tool-changes-2026-07-01"`

  - `"compact-2026-01-12"`

  - `"computer-use-2025-11-24"`

  - `"mcp-tunnels-2026-06-22"`

  - `"structured-outputs-2025-11-13"`

  - `"task-budgets-2026-03-13"`

  - `"thinking-display-updates-2026-08-18"`

  - `"mid-conversation-output-config-2026-07-01"`

  - `"thinking-binding-controls-2026-08-01"`

  - `"mid-conversation-system-clear-at-2026-08-21"`

  - `"compact-2026-09-04"`

  - `"inline-tools-2026-09-15"`

  - `"mcp-client-2026-09-15"`

  - `"ce-plugins-2026-09-01"`

  - `"spend-limit-reads-2026-09-26"`

  - `"telemetry-destinations-2026-08-11"`

  - `"webhooks-2026-10-07"`

  - `"admin-user-sign-out-2026-10-08"`

  - `"message-threads-2026-08-12"`

  - `"analytics-usage-cost-2026-08-24"`

  - `"experimental-claude-tag-2026-10-21"`

  - `"admin-ip-allowlist-2026-10-22"`

  - `"ce-claude-code-managed-settings-2026-10-06"`

  - `"ce-connectors-2026-09-16"`

  - `"ce-project-tags-2026-10-09"`

  - `"efs-2026-10-01"`

  - `"google-managed-data-controls-2026-09-01"`

  - `"mcp-client-2026-11-21"`

  - `"platform-efs-attestation-2026-11-05"`

  - `"resumption-2026-10-08"`

  - `"thinking-display-titles-2026-12-01"`

  - `"user-profiles-billing-2026-10-01"`

- `"anthropic-workspace-id": optional string`

  Optional header to select the Workspace for this request. The value is a Workspace ID (for example, `wrkspc_011CZkZaBF1tNoB5wlCeusgy`).

  Only needed for credentials that can act on more than one Workspace. A credential that belongs to a specific Workspace may omit it; if sent, it must match that Workspace.

## Returns

- `BetaManagedAgentsSession object`

  A Managed Agents `session`.

  - `type: "session"`

  - `id: string`

  - `agent: BetaManagedAgentsSessionAgent`

    Resolved `agent` definition for a `session`. Snapshot of the `agent` at `session` creation time.

    - `type: "agent"`

    - `id: string`

    - `description: string or null`

    - `execution_identity: BetaManagedAgentsExecutionIdentity`

      Execution principal snapshotted from the agent at session creation. Always present; `{"type": "service_account"}` when runs carry no customer-named principal.

      - `BetaManagedAgentsAWSRoleExecutionIdentity object`

        An AWS IAM role principal as returned in API responses.

        - `type: "aws_role"`

        - `role_arn: string`

          The IAM role's ARN.

      - `BetaManagedAgentsServiceAccountExecutionIdentity object`

        The Anthropic-managed service account as returned in API responses.

        - `type: "service_account"`

    - `mcp_servers: array of BetaManagedAgentsMCPServerURLDefinition`

      - `type: "url"`

      - `name: string`

      - `url: string`

    - `model: BetaManagedAgentsModelConfig`

      Model identifier and configuration.

      - `id: BetaManagedAgentsModel`

        The model that will power your agent.

        See [models](https://docs.anthropic.com/en/docs/models-overview) for additional details and options.

        - `"claude-opus-5-6"`

          Powerful intelligence for coding, knowledge work, and long-running agents

        - `"claude-sonnet-5-6"`

          Efficient model for coding and agents

        - `"claude-fable-5-2"`

          Built for the most ambitious work in coding, enterprise workflows, and the sciences

        - `"claude-haiku-5-5"`

          Fastest model for high-volume, real-time tasks

        - `"claude-sonnet-5-5"`

          Efficient model for coding and agents

        - `"claude-opus-5-5"`

          Powerful intelligence for coding, knowledge work, and long-running agents

        - `"claude-fable-5-1"`

          Frontier intelligence for ambitious tasks across coding, scientific discovery, and enterprise workflows

        - `"claude-sonnet-5"`

          Efficient model for coding and agents

        - `"claude-fable-5"`

          Next generation of intelligence for the hardest knowledge work and coding problems

        - `"claude-opus-5"`

          Powerful intelligence for long-running agents and coding

        - `"claude-opus-4-8"`

          Powerful intelligence for long-running agents and coding

        - `"claude-opus-4-7"`

          Powerful intelligence for long-running agents and coding

        - `"claude-opus-4-6"`

          Powerful intelligence for long-running agents and coding

        - `"claude-sonnet-4-6"`

          Best combination of speed and intelligence

        - `"claude-haiku-4-5"`

        - `"claude-haiku-4-5-20251001"`

        - `"claude-opus-4-5"`

          **Deprecated**: Will reach end-of-life on January 22, 2027. Please migrate to claude-opus-5-5. Visit https://docs.anthropic.com/en/docs/resources/model-deprecations for more information.

          Powerful intelligence for long-running agents and coding

        - `"claude-opus-4-5-20251101"`

          **Deprecated**: Will reach end-of-life on January 22, 2027. Please migrate to claude-opus-5-5. Visit https://docs.anthropic.com/en/docs/resources/model-deprecations for more information.

          Powerful intelligence for long-running agents and coding

        - `string`

      - `effort: optional BetaManagedAgentsEffortLow or BetaManagedAgentsEffortMedium or BetaManagedAgentsEffortHigh or 2 more`

        How hard Claude works on each inference call. One of `low`, `medium`, `high`, `xhigh`, `max`. Always present; resolved to the per-model default at save time when not supplied.

        - `BetaManagedAgentsEffortLow object`

          Low effort. Favors latency over reasoning depth.

          - `type: "low"`

        - `BetaManagedAgentsEffortMedium object`

          Medium effort. Balances latency and reasoning depth.

          - `type: "medium"`

        - `BetaManagedAgentsEffortHigh object`

          High effort. Favors reasoning depth.

          - `type: "high"`

        - `BetaManagedAgentsEffortXHigh object`

          Extra-high effort. Not all models accept this level.

          - `type: "xhigh"`

        - `BetaManagedAgentsEffortMax object`

          Maximum effort. Favors reasoning depth over latency.

          - `type: "max"`

      - `inference_geo: optional string`

        Geographic region for model inference. When unset, requests fall through to the workspace's default_inference_geo.

      - `speed: optional "standard" or "fast"`

        Inference speed mode. `fast` provides significantly faster output token generation at premium pricing. Defaults to `standard`. Not all models support `fast`; invalid combinations are rejected at create time.

        - `"standard"`

        - `"fast"`

    - `multiagent: BetaManagedAgentsSessionMultiagent or null`

      Resolved multiagent orchestration configuration. Null when the agent is single-threaded.

      - `BetaManagedAgentsSessionMultiagentCoordinator object`

        Resolved coordinator topology with full agent definitions for each roster member.

        - `type: "coordinator"`

        - `agents: array of BetaManagedAgentsSessionThreadAgent or BetaManagedAgentsAdvisor`

          Full `agent` definitions the coordinator may spawn as session threads.

          - `BetaManagedAgentsSessionThreadAgent object`

            Resolved `agent` definition for a single `session_thread`. Snapshot of the agent at thread creation time. The multiagent roster is not repeated here; read it from `Session.agent`.

            - `type: "agent"`

            - `id: string`

            - `description: string or null`

            - `execution_identity: BetaManagedAgentsExecutionIdentity`

              Execution principal snapshotted from the agent at session creation. Always present; `{"type": "service_account"}` when runs carry no customer-named principal.

            - `mcp_servers: array of BetaManagedAgentsMCPServerURLDefinition`

              - `type: "url"`

              - `name: string`

              - `url: string`

            - `model: BetaManagedAgentsModelConfig`

              Model identifier and configuration.

            - `name: string`

            - `skills: array of BetaManagedAgentsAnthropicSkill or BetaManagedAgentsCustomSkill`

              - `BetaManagedAgentsAnthropicSkill object`

                A resolved Anthropic-managed skill.

                - `type: "anthropic"`

                - `skill_id: string`

                - `version: string`

              - `BetaManagedAgentsCustomSkill object`

                A resolved user-created custom skill.

                - `type: "custom"`

                - `skill_id: string`

                - `version: string`

            - `system: string or null`

            - `tools: array of BetaManagedAgentsAgentToolset20260401 or BetaManagedAgentsMCPToolset or BetaManagedAgentsCustomTool`

              - `BetaManagedAgentsAgentToolset20260401 object`

                - `type: "agent_toolset_20260401"`

                - `configs: array of BetaManagedAgentsAgentToolConfig`

                  - `BetaManagedAgentsBashToolConfig object`

                    Configuration for the bash tool.

                    - `type: "bash"`

                    - `enabled: boolean`

                    - `name: "bash"`

                    - `permission_policy: BetaManagedAgentsAlwaysAllowPolicy or BetaManagedAgentsAlwaysAskPolicy or BetaManagedAgentsAutoPolicy`

                      Permission policy for tool execution.

                      - `BetaManagedAgentsAlwaysAllowPolicy object`

                        Tool calls are automatically approved without user confirmation.

                        - `type: "always_allow"`

                      - `BetaManagedAgentsAlwaysAskPolicy object`

                        Tool calls require user confirmation before execution.

                        - `type: "always_ask"`

                      - `BetaManagedAgentsAutoPolicy object`

                        The server decides each tool call individually: it judges, from the tool, its input, and the session content so far, whether the call is safe to execute or high-risk, and evaluates it to allow when judged safe and to deny when judged high-risk. A call the server cannot reach a judgement on evaluates to ask, or for some causes to deny, for example when the organization is out of credits or has reached a spend limit.

                        - `type: "auto"`

                  - `BetaManagedAgentsEditToolConfig object`

                    Configuration for the edit tool.

                    - `type: "edit"`

                    - `enabled: boolean`

                    - `name: "edit"`

                    - `permission_policy: BetaManagedAgentsAlwaysAllowPolicy or BetaManagedAgentsAlwaysAskPolicy or BetaManagedAgentsAutoPolicy`

                      Permission policy for tool execution.

                      - `BetaManagedAgentsAlwaysAllowPolicy object`

                        Tool calls are automatically approved without user confirmation.

                      - `BetaManagedAgentsAlwaysAskPolicy object`

                        Tool calls require user confirmation before execution.

                      - `BetaManagedAgentsAutoPolicy object`

                        The server decides each tool call individually: it judges, from the tool, its input, and the session content so far, whether the call is safe to execute or high-risk, and evaluates it to allow when judged safe and to deny when judged high-risk. A call the server cannot reach a judgement on evaluates to ask, or for some causes to deny, for example when the organization is out of credits or has reached a spend limit.

                  - `BetaManagedAgentsReadToolConfig object`

                    Configuration for the read tool.

                    - `type: "read"`

                    - `enabled: boolean`

                    - `name: "read"`

                    - `permission_policy: BetaManagedAgentsAlwaysAllowPolicy or BetaManagedAgentsAlwaysAskPolicy or BetaManagedAgentsAutoPolicy`

                      Permission policy for tool execution.

                      - `BetaManagedAgentsAlwaysAllowPolicy object`

                        Tool calls are automatically approved without user confirmation.

                      - `BetaManagedAgentsAlwaysAskPolicy object`

                        Tool calls require user confirmation before execution.

                      - `BetaManagedAgentsAutoPolicy object`

                        The server decides each tool call individually: it judges, from the tool, its input, and the session content so far, whether the call is safe to execute or high-risk, and evaluates it to allow when judged safe and to deny when judged high-risk. A call the server cannot reach a judgement on evaluates to ask, or for some causes to deny, for example when the organization is out of credits or has reached a spend limit.

                  - `BetaManagedAgentsWriteToolConfig object`

                    Configuration for the write tool.

                    - `type: "write"`

                    - `enabled: boolean`

                    - `name: "write"`

                    - `permission_policy: BetaManagedAgentsAlwaysAllowPolicy or BetaManagedAgentsAlwaysAskPolicy or BetaManagedAgentsAutoPolicy`

                      Permission policy for tool execution.

                      - `BetaManagedAgentsAlwaysAllowPolicy object`

                        Tool calls are automatically approved without user confirmation.

                      - `BetaManagedAgentsAlwaysAskPolicy object`

                        Tool calls require user confirmation before execution.

                      - `BetaManagedAgentsAutoPolicy object`

                        The server decides each tool call individually: it judges, from the tool, its input, and the session content so far, whether the call is safe to execute or high-risk, and evaluates it to allow when judged safe and to deny when judged high-risk. A call the server cannot reach a judgement on evaluates to ask, or for some causes to deny, for example when the organization is out of credits or has reached a spend limit.

                  - `BetaManagedAgentsGlobToolConfig object`

                    Configuration for the glob tool.

                    - `type: "glob"`

                    - `enabled: boolean`

                    - `name: "glob"`

                    - `permission_policy: BetaManagedAgentsAlwaysAllowPolicy or BetaManagedAgentsAlwaysAskPolicy or BetaManagedAgentsAutoPolicy`

                      Permission policy for tool execution.

                      - `BetaManagedAgentsAlwaysAllowPolicy object`

                        Tool calls are automatically approved without user confirmation.

                      - `BetaManagedAgentsAlwaysAskPolicy object`

                        Tool calls require user confirmation before execution.

                      - `BetaManagedAgentsAutoPolicy object`

                        The server decides each tool call individually: it judges, from the tool, its input, and the session content so far, whether the call is safe to execute or high-risk, and evaluates it to allow when judged safe and to deny when judged high-risk. A call the server cannot reach a judgement on evaluates to ask, or for some causes to deny, for example when the organization is out of credits or has reached a spend limit.

                  - `BetaManagedAgentsGrepToolConfig object`

                    Configuration for the grep tool.

                    - `type: "grep"`

                    - `enabled: boolean`

                    - `name: "grep"`

                    - `permission_policy: BetaManagedAgentsAlwaysAllowPolicy or BetaManagedAgentsAlwaysAskPolicy or BetaManagedAgentsAutoPolicy`

                      Permission policy for tool execution.

                      - `BetaManagedAgentsAlwaysAllowPolicy object`

                        Tool calls are automatically approved without user confirmation.

                      - `BetaManagedAgentsAlwaysAskPolicy object`

                        Tool calls require user confirmation before execution.

                      - `BetaManagedAgentsAutoPolicy object`

                        The server decides each tool call individually: it judges, from the tool, its input, and the session content so far, whether the call is safe to execute or high-risk, and evaluates it to allow when judged safe and to deny when judged high-risk. A call the server cannot reach a judgement on evaluates to ask, or for some causes to deny, for example when the organization is out of credits or has reached a spend limit.

                  - `BetaManagedAgentsWebFetchToolConfig object`

                    Configuration for the web_fetch tool.

                    - `type: "web_fetch"`

                    - `enabled: boolean`

                    - `name: "web_fetch"`

                    - `permission_policy: BetaManagedAgentsAlwaysAllowPolicy or BetaManagedAgentsAlwaysAskPolicy or BetaManagedAgentsAutoPolicy`

                      Permission policy for tool execution.

                      - `BetaManagedAgentsAlwaysAllowPolicy object`

                        Tool calls are automatically approved without user confirmation.

                      - `BetaManagedAgentsAlwaysAskPolicy object`

                        Tool calls require user confirmation before execution.

                      - `BetaManagedAgentsAutoPolicy object`

                        The server decides each tool call individually: it judges, from the tool, its input, and the session content so far, whether the call is safe to execute or high-risk, and evaluates it to allow when judged safe and to deny when judged high-risk. A call the server cannot reach a judgement on evaluates to ask, or for some causes to deny, for example when the organization is out of credits or has reached a spend limit.

                    - `url_sources: BetaManagedAgentsWebFetchURLSources or null`

                      Which sources contribute URLs the tool may fetch, always in the object form. Null when not set, which allows every source.

                      - `client_tool_results: BetaManagedAgentsWebFetchURLSourceToolFilter or null`

                        Which custom tools' results contribute URLs that may be fetched. Null when not set, which allows every custom tool's results.

                        - `BetaManagedAgentsWebFetchURLSourceAll object`

                          Every URL from this source may be fetched. This is the default.

                          - `type: "all"`

                        - `BetaManagedAgentsWebFetchURLSourceNone object`

                          This source contributes no URLs that may be fetched.

                          - `type: "none"`

                        - `BetaManagedAgentsWebFetchURLSourceOnly object`

                          Only the named tools' results contribute URLs that may be fetched.

                          - `type: "only"`

                          - `tools: array of BetaManagedAgentsWebFetchURLSourceToolReference`

                            The tools whose results contribute. Between 1 and 128 entries, each with a different name. An empty list is rejected; use "none" to allow no tool's results.

                            - `type: "tool_reference"`

                              Must be "tool_reference".

                            - `name: string`

                              Name of the tool. Compared exactly, so upper and lower case letters are different.

                              minLength: 1, maxLength: 128

                        - `BetaManagedAgentsWebFetchURLSourceExcept object`

                          Every tool's results contribute URLs that may be fetched, except the named tools' results.

                          - `type: "except"`

                          - `tools: array of BetaManagedAgentsWebFetchURLSourceToolReference`

                            The tools whose results do not contribute. Between 1 and 128 entries, each with a different name. An empty list is rejected; use "all" to leave out no tool's results.

                            - `type: "tool_reference"`

                              Must be "tool_reference".

                            - `name: string`

                              Name of the tool. Compared exactly, so upper and lower case letters are different.

                              minLength: 1, maxLength: 128

                      - `server_tool_results: BetaManagedAgentsWebFetchURLSourceToolFilter or null`

                        Which of the web_search and web_fetch tools' results contribute URLs that may be fetched. Null when not set, which allows both.

                      - `user_input: BetaManagedAgentsWebFetchURLSourceUserInput or null`

                        Whether URLs in the text of user messages may be fetched. Null when not set, which allows them.

                        - `BetaManagedAgentsWebFetchURLSourceAll object`

                          Every URL from this source may be fetched. This is the default.

                        - `BetaManagedAgentsWebFetchURLSourceNone object`

                          This source contributes no URLs that may be fetched.

                    - `allowed_domains: optional array of string`

                    - `blocked_domains: optional array of string`

                    - `max_content_tokens: optional number or null`

                      format: int32

                  - `BetaManagedAgentsWebSearchToolConfig object`

                    Configuration for the web_search tool.

                    - `type: "web_search"`

                    - `enabled: boolean`

                    - `name: "web_search"`

                    - `permission_policy: BetaManagedAgentsAlwaysAllowPolicy or BetaManagedAgentsAlwaysAskPolicy or BetaManagedAgentsAutoPolicy`

                      Permission policy for tool execution.

                      - `BetaManagedAgentsAlwaysAllowPolicy object`

                        Tool calls are automatically approved without user confirmation.

                      - `BetaManagedAgentsAlwaysAskPolicy object`

                        Tool calls require user confirmation before execution.

                      - `BetaManagedAgentsAutoPolicy object`

                        The server decides each tool call individually: it judges, from the tool, its input, and the session content so far, whether the call is safe to execute or high-risk, and evaluates it to allow when judged safe and to deny when judged high-risk. A call the server cannot reach a judgement on evaluates to ask, or for some causes to deny, for example when the organization is out of credits or has reached a spend limit.

                    - `allowed_domains: optional array of string`

                    - `blocked_domains: optional array of string`

                    - `user_location: optional BetaManagedAgentsUserLocation or null`

                      Approximate user location for search result localization.

                      - `type: "approximate"`

                        Location precision. Only "approximate" is supported.

                      - `city: optional string or null`

                        City name.

                        minLength: 1, maxLength: 255

                      - `country: optional string or null`

                        Two-letter ISO 3166-1 country code, uppercase.

                        pattern: ^[A-Z]{2}$

                      - `region: optional string or null`

                        Region or state name.

                        minLength: 1, maxLength: 255

                      - `timezone: optional string or null`

                        IANA timezone identifier, e.g. "America/Los_Angeles".

                        minLength: 1, maxLength: 255

                - `default_config: BetaManagedAgentsAgentToolsetDefaultConfig`

                  Resolved default configuration for agent tools.

                  - `enabled: boolean`

                  - `permission_policy: BetaManagedAgentsAlwaysAllowPolicy or BetaManagedAgentsAlwaysAskPolicy or BetaManagedAgentsAutoPolicy`

                    Permission policy for tool execution.

                    - `BetaManagedAgentsAlwaysAllowPolicy object`

                      Tool calls are automatically approved without user confirmation.

                    - `BetaManagedAgentsAlwaysAskPolicy object`

                      Tool calls require user confirmation before execution.

                    - `BetaManagedAgentsAutoPolicy object`

                      The server decides each tool call individually: it judges, from the tool, its input, and the session content so far, whether the call is safe to execute or high-risk, and evaluates it to allow when judged safe and to deny when judged high-risk. A call the server cannot reach a judgement on evaluates to ask, or for some causes to deny, for example when the organization is out of credits or has reached a spend limit.

              - `BetaManagedAgentsMCPToolset object`

                - `type: "mcp_toolset"`

                - `configs: array of BetaManagedAgentsMCPToolConfig`

                  - `enabled: boolean`

                  - `name: string`

                  - `permission_policy: BetaManagedAgentsAlwaysAllowPolicy or BetaManagedAgentsAlwaysAskPolicy or BetaManagedAgentsAutoPolicy`

                    Permission policy for tool execution.

                    - `BetaManagedAgentsAlwaysAllowPolicy object`

                      Tool calls are automatically approved without user confirmation.

                    - `BetaManagedAgentsAlwaysAskPolicy object`

                      Tool calls require user confirmation before execution.

                    - `BetaManagedAgentsAutoPolicy object`

                      The server decides each tool call individually: it judges, from the tool, its input, and the session content so far, whether the call is safe to execute or high-risk, and evaluates it to allow when judged safe and to deny when judged high-risk. A call the server cannot reach a judgement on evaluates to ask, or for some causes to deny, for example when the organization is out of credits or has reached a spend limit.

                - `default_config: BetaManagedAgentsMCPToolsetDefaultConfig`

                  Resolved default configuration for all tools from an MCP server.

                  - `enabled: boolean`

                  - `permission_policy: BetaManagedAgentsAlwaysAllowPolicy or BetaManagedAgentsAlwaysAskPolicy or BetaManagedAgentsAutoPolicy`

                    Permission policy for tool execution.

                    - `BetaManagedAgentsAlwaysAllowPolicy object`

                      Tool calls are automatically approved without user confirmation.

                    - `BetaManagedAgentsAlwaysAskPolicy object`

                      Tool calls require user confirmation before execution.

                    - `BetaManagedAgentsAutoPolicy object`

                      The server decides each tool call individually: it judges, from the tool, its input, and the session content so far, whether the call is safe to execute or high-risk, and evaluates it to allow when judged safe and to deny when judged high-risk. A call the server cannot reach a judgement on evaluates to ask, or for some causes to deny, for example when the organization is out of credits or has reached a spend limit.

                - `mcp_server_name: string`

              - `BetaManagedAgentsCustomTool object`

                A custom tool as returned in API responses.

                - `type: "custom"`

                - `description: string`

                - `input_schema: BetaManagedAgentsCustomToolInputSchema`

                  JSON Schema for custom tool input parameters.

                  - `type: "object"`

                  - `properties: optional map[unknown] or null`

                  - `required: optional array of string or null`

                - `name: string`

                - `permission_policy: optional BetaManagedAgentsAlwaysAllowPolicy or BetaManagedAgentsAlwaysAskPolicy or BetaManagedAgentsAutoPolicy`

                  Permission policy for this tool. Can be absent when none was set, which means always_allow.

                  - `BetaManagedAgentsAlwaysAllowPolicy object`

                    Tool calls are automatically approved without user confirmation.

                  - `BetaManagedAgentsAlwaysAskPolicy object`

                    Tool calls require user confirmation before execution.

                  - `BetaManagedAgentsAutoPolicy object`

                    The server decides each tool call individually: it judges, from the tool, its input, and the session content so far, whether the call is safe to execute or high-risk, and evaluates it to allow when judged safe and to deny when judged high-risk. A call the server cannot reach a judgement on evaluates to ask, or for some causes to deny, for example when the organization is out of credits or has reached a spend limit.

            - `version: number`

              format: int32

          - `BetaManagedAgentsAdvisor object`

            Platform advisor roster entry: a model the session's primary thread may consult mid-turn.

            - `type: "advisor"`

            - `model: string`

              The advisor model id.

      - `BetaManagedAgentsSessionMultiagent20261001 object`

        Resolved multiagent configuration with three members, as copied to the `session` at creation.

        - `type: "multiagent_20261001"`

        - `advisor: BetaManagedAgentsMultiagentAdvisor`

          Whether the session's primary thread can consult an advisor model.

          - `BetaManagedAgentsMultiagentAdvisorEnabled object`

            The session's primary thread can consult `model` mid-turn.

            - `type: "enabled"`

            - `model: string`

              The advisor model id.

          - `BetaManagedAgentsMultiagentAdvisorDisabled object`

            The agent has no advisor.

            - `type: "disabled"`

        - `subagents: BetaManagedAgentsSessionMultiagentSubagents`

          Whether the agent can spawn session threads.

          - `BetaManagedAgentsSessionMultiagentSubagentsEnabled object`

            The agent can spawn session threads.

            - `type: "enabled"`

            - `inline_agents: BetaManagedAgentsMultiagentInlineAgents`

              Whether the agent can define inline agents, which are not saved, when it spawns session threads.

              - `BetaManagedAgentsMultiagentInlineAgentsEnabled object`

                The agent can define inline agents.

                - `type: "enabled"`

              - `BetaManagedAgentsMultiagentInlineAgentsDisabled object`

                The agent cannot define inline agents.

                - `type: "disabled"`

            - `predefined_agents: array of BetaManagedAgentsSessionThreadAgent`

              Full `agent` definitions of the predefined agents, which are saved agents that this agent can spawn as session threads.

              - `type: "agent"`

              - `id: string`

              - `description: string or null`

              - `execution_identity: BetaManagedAgentsExecutionIdentity`

                Execution principal snapshotted from the agent at session creation. Always present; `{"type": "service_account"}` when runs carry no customer-named principal.

              - `mcp_servers: array of BetaManagedAgentsMCPServerURLDefinition`

              - `model: BetaManagedAgentsModelConfig`

                Model identifier and configuration.

              - `name: string`

              - `skills: array of BetaManagedAgentsAnthropicSkill or BetaManagedAgentsCustomSkill`

              - `system: string or null`

              - `tools: array of BetaManagedAgentsAgentToolset20260401 or BetaManagedAgentsMCPToolset or BetaManagedAgentsCustomTool`

              - `version: number`

                format: int32

          - `BetaManagedAgentsMultiagentSubagentsDisabled object`

            The agent cannot spawn session threads.

            - `type: "disabled"`

        - `workflows: BetaManagedAgentsSessionMultiagentWorkflows`

          Whether the agent can start workflow runs.

          - `BetaManagedAgentsSessionMultiagentWorkflowsEnabled object`

            The agent can start workflow runs.

            - `type: "enabled"`

            - `inline_agents: BetaManagedAgentsMultiagentInlineAgents`

              Whether a run's plan can define inline agents, which are not saved.

            - `predefined_agents: array of BetaManagedAgentsSessionThreadAgent`

              Full `agent` definitions of the predefined agents, which are saved agents that a run's plan can use.

              - `type: "agent"`

              - `id: string`

              - `description: string or null`

              - `execution_identity: BetaManagedAgentsExecutionIdentity`

                Execution principal snapshotted from the agent at session creation. Always present; `{"type": "service_account"}` when runs carry no customer-named principal.

              - `mcp_servers: array of BetaManagedAgentsMCPServerURLDefinition`

              - `model: BetaManagedAgentsModelConfig`

                Model identifier and configuration.

              - `name: string`

              - `skills: array of BetaManagedAgentsAnthropicSkill or BetaManagedAgentsCustomSkill`

              - `system: string or null`

              - `tools: array of BetaManagedAgentsAgentToolset20260401 or BetaManagedAgentsMCPToolset or BetaManagedAgentsCustomTool`

              - `version: number`

                format: int32

          - `BetaManagedAgentsMultiagentWorkflowsDisabled object`

            The agent cannot start workflow runs.

            - `type: "disabled"`

    - `name: string`

    - `skills: array of BetaManagedAgentsAnthropicSkill or BetaManagedAgentsCustomSkill`

      - `BetaManagedAgentsAnthropicSkill object`

        A resolved Anthropic-managed skill.

      - `BetaManagedAgentsCustomSkill object`

        A resolved user-created custom skill.

    - `system: string or null`

    - `tools: array of BetaManagedAgentsAgentToolset20260401 or BetaManagedAgentsMCPToolset or BetaManagedAgentsCustomTool`

      - `BetaManagedAgentsAgentToolset20260401 object`

      - `BetaManagedAgentsMCPToolset object`

      - `BetaManagedAgentsCustomTool object`

        A custom tool as returned in API responses.

    - `version: number`

      format: int32

  - `archived_at: string or null`

    When the session was archived. Null if not archived.

    format: date-time

  - `async_tools: BetaManagedAgentsSessionAsyncTools`

    Whether the agent can keep working and respond to messages while its tool calls run.

    - `BetaManagedAgentsSessionAsyncToolsEnabled object`

      The agent can keep working while its tool calls run.

      - `type: "enabled"`

    - `BetaManagedAgentsSessionAsyncToolsDisabled object`

      The agent waits for the results of its tool calls before resuming work.

      - `type: "disabled"`

  - `budget: BetaManagedAgentsBudgetLimit or null`

    The session's enforced spend ceiling, or null when no budget is set.

    - `type: "limit"`

    - `max_list_cost: BetaMonetaryAmount`

      Maximum list cost the session may accrue. List price is used regardless of any negotiated discount, so the cap fires at or before the actual charge.

      - `amount: string`

        Amount in minor units of the currency, as an integer decimal string with no leading zeros: "2500" is $25.00 and "50" is fifty cents. A string rather than a number so no float rounding is ever applied.

        maxLength: 19, pattern: ^(0|[1-9]\d*)$

      - `currency: BetaCurrency`

        Uppercase ISO-4217 currency code. `USD` is the only currency currently supported; the accepted set is closed and grows only when a new currency is priced.

  - `created_at: string`

    A timestamp in RFC 3339 format

    format: date-time

  - `environment_id: string`

  - `metadata: map[string]`

  - `outcome_evaluations: array of BetaManagedAgentsOutcomeEvaluationResource`

    Per-outcome evaluation state. One entry per `define_outcome` event sent to the session.

    - `type: "outcome_evaluation"`

    - `completed_at: string or null`

      When the outcome reached a terminal result. Null while `pending`/`running`/`evaluating`.

      format: date-time

    - `description: string`

      What the agent should produce.

    - `explanation: string or null`

      Grader's verdict text from the most recent evaluation. For `satisfied`, explains why criteria are met; for `needs_revision` (intermediate), what's missing; for `failed`, why unrecoverable.

    - `iteration: number`

      0-indexed revision cycle the outcome is currently on.

      format: int32

    - `outcome_id: string`

      Server-generated outc_ ID for this outcome.

    - `result: string`

      Current evaluation state. `pending` before the agent begins work; `running` while producing or revising; `evaluating` while the grader scores; `satisfied`/`max_iterations_reached`/`failed`/`interrupted` are terminal.

  - `resources: array of BetaManagedAgentsSessionResource`

    - `BetaManagedAgentsGitHubRepositoryResource object`

      - `type: "github_repository"`

      - `id: string`

      - `created_at: string`

        A timestamp in RFC 3339 format

        format: date-time

      - `mount_path: string`

      - `updated_at: string`

        A timestamp in RFC 3339 format

        format: date-time

      - `url: string`

      - `checkout: optional BetaManagedAgentsBranchCheckout or BetaManagedAgentsCommitCheckout or null`

        - `BetaManagedAgentsBranchCheckout object`

          - `type: "branch"`

          - `name: string`

            Branch name to check out.

            minLength: 1, maxLength: 255

        - `BetaManagedAgentsCommitCheckout object`

          - `type: "commit"`

          - `sha: string`

            Full commit SHA to check out.

            minLength: 7, maxLength: 64, pattern: ^[0-9a-fA-F]+$

    - `BetaManagedAgentsFileResource object`

      - `type: "file"`

      - `id: string`

      - `created_at: string`

        A timestamp in RFC 3339 format

        format: date-time

      - `file_id: string`

      - `mount_path: string`

      - `updated_at: string`

        A timestamp in RFC 3339 format

        format: date-time

    - `BetaManagedAgentsMemoryStoreResource object`

      A memory store attached to an agent session.

      - `type: "memory_store"`

      - `memory_store_id: string`

        The memory store ID (memstore_...). Must belong to the caller's organization and workspace.

        pattern: ^memstore_[a-zA-Z0-9_]+$

      - `access: optional "read_write" or "read_only" or null`

        Access mode for the mounted store. Defaults to `read_write`. `read_only` mounts the store as a read-only filesystem.

        - `"read_write"`

        - `"read_only"`

      - `description: optional string`

        Description of the memory store, snapshotted at attach time. Rendered into the agent's system prompt. Empty string when the store has no description.

      - `instructions: optional string or null`

        Per-attachment guidance for the agent on how to use this store. Rendered into the memory section of the system prompt. Max 4096 chars.

        maxLength: 4096

      - `mount_path: optional string or null`

        Filesystem path where the store is mounted in the session container, e.g. /mnt/memory/user-preferences. Derived from the store's name. Output-only.

      - `name: optional string or null`

        Display name of the memory store, snapshotted at attach time. Later edits to the store's name do not propagate to this resource.

  - `stats: BetaManagedAgentsSessionStats`

    Timing statistics for the session.

    - `active_seconds: optional number`

      Cumulative time in seconds the session spent in `running` status. Excludes idle time.

      format: double

    - `duration_seconds: optional number`

      Elapsed time since session creation in seconds. For terminated sessions, frozen at the final update.

      format: double

  - `status: "rescheduling" or "running" or "idle" or "terminated"`

    - `"rescheduling"`

      Transient error occurred, retrying automatically.

    - `"running"`

      Agent is actively executing.

    - `"idle"`

      Agent is waiting for input, including user messages or tool confirmations. Sessions start in idle.

    - `"terminated"`

      Session has ended, either due to an error or completion.

  - `title: string or null`

  - `updated_at: string`

    A timestamp in RFC 3339 format

    format: date-time

  - `usage: BetaManagedAgentsSessionUsage`

    Cumulative token usage for the session.

    - `active_seconds: optional number`

      Cumulative time in seconds during which the session had at least one thread in running status. Overlapping activity from concurrent threads is counted once, unlike `stats.active_seconds`, which sums each thread's own active time. This is the duration the session's runtime cost is priced on.

      format: double

    - `cache_creation: optional BetaManagedAgentsCacheCreationUsage`

      Tokens used to create prompt cache entries, broken down by cache TTL.

      - `ephemeral_1h_input_tokens: optional number`

        Tokens used to create 1-hour ephemeral cache entries.

        format: int64

      - `ephemeral_5m_input_tokens: optional number`

        Tokens used to create 5-minute ephemeral cache entries.

        format: int64

    - `cache_read_input_tokens: optional number`

      Total tokens read from prompt cache.

      format: int64

    - `input_tokens: optional number`

      Total input tokens consumed across all turns.

      format: int64

    - `list_cost: optional BetaMonetaryAmount or null`

      Cumulative list cost of the session across all turns, priced at public list rates. Absent until cost tracking is available for the session.

    - `output_tokens: optional number`

      Total output tokens generated across all turns.

      format: int64

    - `server_tool_use: optional BetaManagedAgentsServerToolUsage or null`

      Cumulative server-executed tool usage across all turns. Absent until server-tool tracking is available for the session.

      - `web_fetch_requests: optional number`

        Number of server-executed web fetch requests.

        format: int32

      - `web_search_requests: optional number`

        Number of server-executed web search requests.

        format: int32

  - `vault_ids: array of string`

    Vault IDs attached to the session at creation. Empty when no vaults were supplied.

  - `deployment_id: optional string or null`

    Deployment ID when the session was created from a deployment reference. Null otherwise.

## Example

```bash
curl https://api.anthropic.com/v1/sessions/$SESSION_ID \
    -H 'anthropic-version: 2026-10-21' \
    -H 'anthropic-beta: managed-agents-2026-04-01' \
    -H "Authorization: Bearer $ANTHROPIC_API_KEY"
```

### Response (200)

```json
{
  "id": "sesn_011CZkZAtmR3yMPDzynEDxu7",
  "agent": {
    "id": "agent_011CZkYpogX7uDKUyvBTophP",
    "description": "A general-purpose starter agent.",
    "execution_identity": {
      "type": "service_account"
    },
    "mcp_servers": [
      {
        "name": "example-mcp",
        "type": "url",
        "url": "https://example-server.modelcontextprotocol.io/sse"
      }
    ],
    "model": {
      "id": "claude-opus-5-5",
      "effort": {
        "type": "low"
      },
      "inference_geo": "inference_geo",
      "speed": "standard"
    },
    "multiagent": null,
    "name": "My First Agent",
    "skills": [
      {
        "skill_id": "xlsx",
        "type": "anthropic",
        "version": "1"
      },
      {
        "skill_id": "skill_011CZkZFNu9hAbo3jZPRgTmx",
        "type": "custom",
        "version": "2"
      }
    ],
    "system": "You are a general-purpose agent that can research, write code, run commands, and use connected tools to complete the user's task end to end.",
    "tools": [
      {
        "configs": [],
        "default_config": {
          "enabled": true,
          "permission_policy": {
            "type": "always_ask"
          }
        },
        "type": "agent_toolset_20260401"
      }
    ],
    "type": "agent",
    "version": 1
  },
  "archived_at": null,
  "async_tools": {
    "type": "disabled"
  },
  "budget": null,
  "created_at": "2026-03-15T10:00:00Z",
  "environment_id": "env_011CZkZ9X2dpNyB7HsEFoRfW",
  "metadata": {},
  "outcome_evaluations": [
    {
      "completed_at": "2026-03-15T10:02:31Z",
      "description": "Produce a 2-page summary as summary.md",
      "explanation": "All five sections present with inline citations.",
      "iteration": 0,
      "outcome_id": "outc_011CZkZRSw2kEfs6ncTVmjxP",
      "result": "satisfied",
      "type": "outcome_evaluation"
    }
  ],
  "resources": [
    {
      "id": "sesrsc_011CZkZBJq5dWxk9fVLNcPht",
      "created_at": "2026-03-15T10:00:00Z",
      "file_id": "file_011CNha8iCJcU1wXNR6q4V8w",
      "mount_path": "/uploads/receipt.pdf",
      "type": "file",
      "updated_at": "2026-03-15T10:00:00Z"
    },
    {
      "id": "sesrsc_011CZkZCKr6eXym1gWMPdQiu",
      "created_at": "2026-03-15T10:00:00Z",
      "mount_path": "/workspace/example-repo",
      "type": "github_repository",
      "updated_at": "2026-03-15T10:00:00Z",
      "url": "https://github.com/example-org/example-repo",
      "checkout": {
        "name": "main",
        "type": "branch"
      }
    }
  ],
  "stats": {
    "active_seconds": 0,
    "duration_seconds": 0
  },
  "status": "idle",
  "title": "Order #1234 inquiry",
  "type": "session",
  "updated_at": "2026-03-15T10:00:00Z",
  "usage": {
    "active_seconds": 0,
    "cache_creation": {
      "ephemeral_1h_input_tokens": 0,
      "ephemeral_5m_input_tokens": 0
    },
    "cache_read_input_tokens": 0,
    "input_tokens": 0,
    "list_cost": {
      "amount": "2500",
      "currency": "USD"
    },
    "output_tokens": 0,
    "server_tool_use": {
      "web_fetch_requests": 0,
      "web_search_requests": 3
    }
  },
  "vault_ids": [
    "vlt_011CZkZDLs7fYzm1hXNPeRjv"
  ],
  "deployment_id": "deployment_id"
}
```

## Example (Claude Platform on AWS)

```bash
curl https://aws-external-anthropic.$AWS_REGION.api.aws/v1/sessions/$SESSION_ID \
    -H 'anthropic-version: 2026-10-21' \
    -H 'anthropic-beta: managed-agents-2026-04-01' \
    --aws-sigv4 "aws:amz:$AWS_REGION:aws-external-anthropic" \
    --user "$AWS_ACCESS_KEY_ID:$AWS_SECRET_ACCESS_KEY" \
    -H "x-amz-security-token: $AWS_SESSION_TOKEN" \
    -H "anthropic-workspace-id: $ANTHROPIC_AWS_WORKSPACE_ID"
```

## Example (Google Cloud, Anthropic managed)

```bash
curl https://claude.googleapis.com/v1/projects/$ANTHROPIC_GOOGLE_CLOUD_PROJECT/locations/global/workspaces/$ANTHROPIC_GOOGLE_CLOUD_WORKSPACE_ID/invoke/v1/sessions/$SESSION_ID \
    -H 'anthropic-version: 2026-10-21' \
    -H 'anthropic-beta: managed-agents-2026-04-01' \
    -H "Authorization: Bearer $(gcloud auth application-default print-access-token)"
```