---
title: Get Session Resource
url: https://platform.claude.com/docs/en/api/beta/sessions/resources/retrieve
---

# Get Session Resource

**GET** `/v1/sessions/{session_id}/resources/{resource_id}`

Get Session Resource

## Path parameters

- `session_id: string`

- `resource_id: string`

## Headers

- `"anthropic-version": optional string`

  The version of the Claude API you want to use.

  Read more about versioning and our version history [here](https://platform.claude.com/docs/en/api/versioning?sdk=http).

- `"anthropic-beta": optional array of AnthropicBeta`

  This endpoint is in beta: requests must send `managed-agents-2026-04-01` in this header.

  - `string`

  - `"computer-use-2024-10-22"`

  - `"computer-use-2025-01-24"`

  - `"output-128k-2025-02-19"`

  - `"mcp-client-2025-04-04"`

  - `"mcp-client-2025-11-20"`

  - `"dev-full-thinking-2025-05-14"`

  - `"interleaved-thinking-2025-05-14"`

  - `"code-execution-2025-05-22"`

  - `"context-1m-2025-08-07"`

  - `"context-management-2025-06-27"`

  - `"model-context-window-exceeded-2025-08-26"`

  - `"fast-mode-2026-02-01"`

  - `"output-300k-2026-03-24"`

  - `"user-profiles-2026-03-24"`

  - `"user-profiles-2026-08-18"`

  - `"user-profiles-2026-09-04"`

  - `"advisor-tool-2026-03-01"`

  - `"managed-agents-2026-04-01"`

  - `"dreaming-2026-04-21"`

  - `"thinking-token-count-2026-05-13"`

  - `"server-side-fallback-2026-06-01"`

  - `"server-side-fallback-2026-07-01"`

  - `"fallback-credit-2026-06-01"`

  - `"fallback-credit-2026-07-01"`

  - `"agent-memory-2026-07-22"`

  - `"mid-conversation-tool-changes-2026-07-01"`

  - `"compact-2026-01-12"`

  - `"computer-use-2025-11-24"`

  - `"mcp-tunnels-2026-06-22"`

  - `"structured-outputs-2025-11-13"`

  - `"task-budgets-2026-03-13"`

  - `"thinking-display-updates-2026-08-18"`

  - `"mid-conversation-output-config-2026-07-01"`

  - `"thinking-binding-controls-2026-08-01"`

  - `"mid-conversation-system-clear-at-2026-08-21"`

  - `"compact-2026-09-04"`

  - `"inline-tools-2026-09-15"`

  - `"mcp-client-2026-09-15"`

  - `"ce-plugins-2026-09-01"`

  - `"spend-limit-reads-2026-09-26"`

  - `"telemetry-destinations-2026-08-11"`

  - `"webhooks-2026-10-07"`

  - `"admin-user-sign-out-2026-10-08"`

  - `"message-threads-2026-08-12"`

  - `"analytics-usage-cost-2026-08-24"`

  - `"experimental-claude-tag-2026-10-21"`

  - `"admin-ip-allowlist-2026-10-22"`

  - `"ce-claude-code-managed-settings-2026-10-06"`

  - `"ce-connectors-2026-09-16"`

  - `"ce-project-tags-2026-10-09"`

  - `"efs-2026-10-01"`

  - `"google-managed-data-controls-2026-09-01"`

  - `"mcp-client-2026-11-21"`

  - `"platform-efs-attestation-2026-11-05"`

  - `"resumption-2026-10-08"`

  - `"thinking-display-titles-2026-12-01"`

  - `"user-profiles-billing-2026-10-01"`

- `"anthropic-workspace-id": optional string`

  Optional header to select the Workspace for this request. The value is a Workspace ID (for example, `wrkspc_011CZkZaBF1tNoB5wlCeusgy`).

  Only needed for credentials that can act on more than one Workspace. A credential that belongs to a specific Workspace may omit it; if sent, it must match that Workspace.

## Returns

- `BetaManagedAgentsGitHubRepositoryResource object`

  - `type: "github_repository"`

  - `id: string`

  - `created_at: string`

    A timestamp in RFC 3339 format

    format: date-time

  - `mount_path: string`

  - `updated_at: string`

    A timestamp in RFC 3339 format

    format: date-time

  - `url: string`

  - `checkout: optional BetaManagedAgentsBranchCheckout or BetaManagedAgentsCommitCheckout or null`

    - `BetaManagedAgentsBranchCheckout object`

      - `type: "branch"`

      - `name: string`

        Branch name to check out.

        minLength: 1, maxLength: 255

    - `BetaManagedAgentsCommitCheckout object`

      - `type: "commit"`

      - `sha: string`

        Full commit SHA to check out.

        minLength: 7, maxLength: 64, pattern: ^[0-9a-fA-F]+$

- `BetaManagedAgentsFileResource object`

  - `type: "file"`

  - `id: string`

  - `created_at: string`

    A timestamp in RFC 3339 format

    format: date-time

  - `file_id: string`

  - `mount_path: string`

  - `updated_at: string`

    A timestamp in RFC 3339 format

    format: date-time

- `BetaManagedAgentsMemoryStoreResource object`

  A memory store attached to an agent session.

  - `type: "memory_store"`

  - `memory_store_id: string`

    The memory store ID (memstore_...). Must belong to the caller's organization and workspace.

    pattern: ^memstore_[a-zA-Z0-9_]+$

  - `access: optional "read_write" or "read_only" or null`

    Access mode for the mounted store. Defaults to `read_write`. `read_only` mounts the store as a read-only filesystem.

    - `"read_write"`

    - `"read_only"`

  - `description: optional string`

    Description of the memory store, snapshotted at attach time. Rendered into the agent's system prompt. Empty string when the store has no description.

  - `instructions: optional string or null`

    Per-attachment guidance for the agent on how to use this store. Rendered into the memory section of the system prompt. Max 4096 chars.

    maxLength: 4096

  - `mount_path: optional string or null`

    Filesystem path where the store is mounted in the session container, e.g. /mnt/memory/user-preferences. Derived from the store's name. Output-only.

  - `name: optional string or null`

    Display name of the memory store, snapshotted at attach time. Later edits to the store's name do not propagate to this resource.

## Example

```bash
curl https://api.anthropic.com/v1/sessions/$SESSION_ID/resources/$RESOURCE_ID \
    -H 'anthropic-version: 2026-10-21' \
    -H 'anthropic-beta: managed-agents-2026-04-01' \
    -H "Authorization: Bearer $ANTHROPIC_API_KEY"
```

### Response (200)

```json
{
  "id": "sesrsc_011CZkZCKr6eXym1gWMPdQiu",
  "created_at": "2026-03-15T10:00:00Z",
  "mount_path": "/workspace/example-repo",
  "type": "github_repository",
  "updated_at": "2026-03-15T10:00:00Z",
  "url": "https://github.com/example-org/example-repo",
  "checkout": {
    "name": "main",
    "type": "branch"
  }
}
```

## Example (Claude Platform on AWS)

```bash
curl https://aws-external-anthropic.$AWS_REGION.api.aws/v1/sessions/$SESSION_ID/resources/$RESOURCE_ID \
    -H 'anthropic-version: 2026-10-21' \
    -H 'anthropic-beta: managed-agents-2026-04-01' \
    --aws-sigv4 "aws:amz:$AWS_REGION:aws-external-anthropic" \
    --user "$AWS_ACCESS_KEY_ID:$AWS_SECRET_ACCESS_KEY" \
    -H "x-amz-security-token: $AWS_SESSION_TOKEN" \
    -H "anthropic-workspace-id: $ANTHROPIC_AWS_WORKSPACE_ID"
```

## Example (Google Cloud, Anthropic managed)

```bash
curl https://claude.googleapis.com/v1/projects/$ANTHROPIC_GOOGLE_CLOUD_PROJECT/locations/global/workspaces/$ANTHROPIC_GOOGLE_CLOUD_WORKSPACE_ID/invoke/v1/sessions/$SESSION_ID/resources/$RESOURCE_ID \
    -H 'anthropic-version: 2026-10-21' \
    -H 'anthropic-beta: managed-agents-2026-04-01' \
    -H "Authorization: Bearer $(gcloud auth application-default print-access-token)"
```