---
title: Get Session Thread (Amazon Bedrock)
url: https://platform.claude.com/docs/en/api/beta/bedrock/sessions/threads/retrieve
---

# Get Session Thread (Amazon Bedrock)

**GET** `/anthropic/v1/sessions/{session_id}/threads/{thread_id}`

Get Session Thread

## Path parameters

- `session_id: string`

  Unique identifier of the session the thread belongs to.

- `thread_id: string`

  Unique identifier of the thread to retrieve.

## Headers

- `"anthropic-version": optional string`

  The version of the Claude API you want to use.

  Read more about versioning and our version history [here](https://platform.claude.com/docs/en/api/versioning?sdk=http).

- `"anthropic-beta": optional array of AnthropicBeta`

  This endpoint is in beta: requests must send `managed-agents-2026-04-01` in this header.

  - `string`

  - `"computer-use-2024-10-22"`

  - `"computer-use-2025-01-24"`

  - `"output-128k-2025-02-19"`

  - `"mcp-client-2025-04-04"`

  - `"mcp-client-2025-11-20"`

  - `"dev-full-thinking-2025-05-14"`

  - `"interleaved-thinking-2025-05-14"`

  - `"code-execution-2025-05-22"`

  - `"context-1m-2025-08-07"`

  - `"context-management-2025-06-27"`

  - `"model-context-window-exceeded-2025-08-26"`

  - `"fast-mode-2026-02-01"`

  - `"output-300k-2026-03-24"`

  - `"user-profiles-2026-03-24"`

  - `"user-profiles-2026-08-18"`

  - `"user-profiles-2026-09-04"`

  - `"advisor-tool-2026-03-01"`

  - `"managed-agents-2026-04-01"`

  - `"dreaming-2026-04-21"`

  - `"thinking-token-count-2026-05-13"`

  - `"server-side-fallback-2026-06-01"`

  - `"server-side-fallback-2026-07-01"`

  - `"fallback-credit-2026-06-01"`

  - `"fallback-credit-2026-07-01"`

  - `"agent-memory-2026-07-22"`

  - `"mid-conversation-tool-changes-2026-07-01"`

  - `"compact-2026-01-12"`

  - `"computer-use-2025-11-24"`

  - `"mcp-tunnels-2026-06-22"`

  - `"structured-outputs-2025-11-13"`

  - `"task-budgets-2026-03-13"`

  - `"thinking-display-updates-2026-08-18"`

  - `"mid-conversation-output-config-2026-07-01"`

  - `"thinking-binding-controls-2026-08-01"`

  - `"mid-conversation-system-clear-at-2026-08-21"`

  - `"compact-2026-09-04"`

  - `"inline-tools-2026-09-15"`

  - `"mcp-client-2026-09-15"`

  - `"ce-plugins-2026-09-01"`

  - `"spend-limit-reads-2026-09-26"`

  - `"telemetry-destinations-2026-08-11"`

  - `"webhooks-2026-10-07"`

  - `"admin-user-sign-out-2026-10-08"`

  - `"message-threads-2026-08-12"`

  - `"analytics-usage-cost-2026-08-24"`

  - `"experimental-claude-tag-2026-10-21"`

  - `"admin-ip-allowlist-2026-10-22"`

  - `"ce-claude-code-managed-settings-2026-10-06"`

  - `"ce-connectors-2026-09-16"`

  - `"ce-project-tags-2026-10-09"`

  - `"efs-2026-10-01"`

  - `"google-managed-data-controls-2026-09-01"`

  - `"mcp-client-2026-11-21"`

  - `"platform-efs-attestation-2026-11-05"`

  - `"resumption-2026-10-08"`

  - `"thinking-display-titles-2026-12-01"`

  - `"user-profiles-billing-2026-10-01"`

## Returns

- `BetaManagedAgentsBedrockSessionThread object`

  An execution thread within a `session` on Amazon Bedrock. Each session has one primary thread plus zero or more child threads.

  - `type: "session_thread"`

  - `id: string`

    Unique identifier for this thread.

    pattern: ^sthr_(local_)?01[1-9A-HJ-NP-Za-km-z]{22}$

  - `agent: BetaManagedAgentsBedrockSessionThreadAgentEntry`

    Resolved agent definition for this thread. Snapshot of the agent at thread creation time.

    - `BetaManagedAgentsBedrockSessionThreadAgent object`

      Resolved `agent` definition for a single `session_thread` on Amazon Bedrock. Snapshot of the agent at thread creation time. The multiagent roster is not repeated here; read it from the session's `agent`.

      - `type: "agent"`

      - `id: string`

        Unique identifier of the agent.

      - `description: string or null`

        Description of what the agent does. Null if unset.

      - `mcp_servers: array of BetaManagedAgentsGatewayMCPServer`

        MCP servers the agent connects to.

        - `BetaManagedAgentsAWSAgentCoreGatewayMCPServer object`

          MCP server connection through an Amazon Bedrock AgentCore gateway as returned in API responses.

          - `type: "aws_agentcore_gateway"`

          - `gateway_arn: string`

            ARN of the gateway.

          - `name: string`

            Unique name of this server, referenced by mcp_toolset configurations.

      - `model: BetaManagedAgentsModelConfig`

        Model the agent uses.

        - `id: BetaManagedAgentsModel`

          The model that will power your agent.

          See [models](https://docs.anthropic.com/en/docs/models-overview) for additional details and options.

          - `"claude-opus-5-6"`

            Powerful intelligence for coding, knowledge work, and long-running agents

          - `"claude-sonnet-5-6"`

            Efficient model for coding and agents

          - `"claude-fable-5-2"`

            Built for the most ambitious work in coding, enterprise workflows, and the sciences

          - `"claude-haiku-5-5"`

            Fastest model for high-volume, real-time tasks

          - `"claude-sonnet-5-5"`

            Efficient model for coding and agents

          - `"claude-opus-5-5"`

            Powerful intelligence for coding, knowledge work, and long-running agents

          - `"claude-fable-5-1"`

            Frontier intelligence for ambitious tasks across coding, scientific discovery, and enterprise workflows

          - `"claude-sonnet-5"`

            Efficient model for coding and agents

          - `"claude-fable-5"`

            Next generation of intelligence for the hardest knowledge work and coding problems

          - `"claude-opus-5"`

            Powerful intelligence for long-running agents and coding

          - `"claude-opus-4-8"`

            Powerful intelligence for long-running agents and coding

          - `"claude-opus-4-7"`

            Powerful intelligence for long-running agents and coding

          - `"claude-opus-4-6"`

            Powerful intelligence for long-running agents and coding

          - `"claude-sonnet-4-6"`

            Best combination of speed and intelligence

          - `"claude-haiku-4-5"`

          - `"claude-haiku-4-5-20251001"`

          - `"claude-opus-4-5"`

            **Deprecated**: Will reach end-of-life on January 22, 2027. Please migrate to claude-opus-5-5. Visit https://docs.anthropic.com/en/docs/resources/model-deprecations for more information.

            Powerful intelligence for long-running agents and coding

          - `"claude-opus-4-5-20251101"`

            **Deprecated**: Will reach end-of-life on January 22, 2027. Please migrate to claude-opus-5-5. Visit https://docs.anthropic.com/en/docs/resources/model-deprecations for more information.

            Powerful intelligence for long-running agents and coding

          - `string`

        - `effort: optional BetaManagedAgentsEffortLow or BetaManagedAgentsEffortMedium or BetaManagedAgentsEffortHigh or 2 more`

          How hard Claude works on each inference call. One of `low`, `medium`, `high`, `xhigh`, `max`. Always present; resolved to the per-model default at save time when not supplied.

          - `BetaManagedAgentsEffortLow object`

            Low effort. Favors latency over reasoning depth.

            - `type: "low"`

          - `BetaManagedAgentsEffortMedium object`

            Medium effort. Balances latency and reasoning depth.

            - `type: "medium"`

          - `BetaManagedAgentsEffortHigh object`

            High effort. Favors reasoning depth.

            - `type: "high"`

          - `BetaManagedAgentsEffortXHigh object`

            Extra-high effort. Not all models accept this level.

            - `type: "xhigh"`

          - `BetaManagedAgentsEffortMax object`

            Maximum effort. Favors reasoning depth over latency.

            - `type: "max"`

        - `inference_geo: optional string`

          Geographic region for model inference. When unset, requests fall through to the workspace's default_inference_geo.

        - `speed: optional "standard" or "fast"`

          Inference speed mode. `fast` provides significantly faster output token generation at premium pricing. Defaults to `standard`. Not all models support `fast`; invalid combinations are rejected at create time.

          - `"standard"`

          - `"fast"`

      - `name: string`

        Human-readable name of the agent.

      - `skills: array of BetaManagedAgentsSandboxSkill`

        Folders of skills available to the agent, with `{session_id}` filled in.

        - `BetaManagedAgentsSandboxPathSkill object`

          A folder in the session's sandbox that contains skills, as returned in API responses.

          - `type: "sandbox_path"`

          - `path: string`

            Absolute path of the folder.

        - `BetaManagedAgentsS3MountSkill object`

          An S3 folder that contains skills, as returned in API responses.

          - `type: "s3_mount"`

          - `mount_path: string`

            Where the folder is mounted in the sandbox.

          - `region: string`

            AWS Region of the bucket.

          - `s3_uri: string`

            The S3 folder, with exactly one trailing `/`. `{session_id}` is returned as written.

      - `system: string or null`

        System prompt. Null if unset.

      - `tools: array of BetaManagedAgentsBedrockAgentTool`

        Tool configurations available to the agent.

        - `BetaManagedAgentsAgentToolset20260401 object`

          - `type: "agent_toolset_20260401"`

          - `configs: array of BetaManagedAgentsAgentToolConfig`

            - `BetaManagedAgentsBashToolConfig object`

              Configuration for the bash tool.

              - `type: "bash"`

              - `enabled: boolean`

              - `name: "bash"`

              - `permission_policy: BetaManagedAgentsAlwaysAllowPolicy or BetaManagedAgentsAlwaysAskPolicy or BetaManagedAgentsAutoPolicy`

                Permission policy for tool execution.

                - `BetaManagedAgentsAlwaysAllowPolicy object`

                  Tool calls are automatically approved without user confirmation.

                  - `type: "always_allow"`

                - `BetaManagedAgentsAlwaysAskPolicy object`

                  Tool calls require user confirmation before execution.

                  - `type: "always_ask"`

                - `BetaManagedAgentsAutoPolicy object`

                  The server decides each tool call individually: it judges, from the tool, its input, and the session content so far, whether the call is safe to execute or high-risk, and evaluates it to allow when judged safe and to deny when judged high-risk. A call the server cannot reach a judgement on evaluates to ask, or for some causes to deny, for example when the organization is out of credits or has reached a spend limit.

                  - `type: "auto"`

            - `BetaManagedAgentsEditToolConfig object`

              Configuration for the edit tool.

              - `type: "edit"`

              - `enabled: boolean`

              - `name: "edit"`

              - `permission_policy: BetaManagedAgentsAlwaysAllowPolicy or BetaManagedAgentsAlwaysAskPolicy or BetaManagedAgentsAutoPolicy`

                Permission policy for tool execution.

                - `BetaManagedAgentsAlwaysAllowPolicy object`

                  Tool calls are automatically approved without user confirmation.

                - `BetaManagedAgentsAlwaysAskPolicy object`

                  Tool calls require user confirmation before execution.

                - `BetaManagedAgentsAutoPolicy object`

                  The server decides each tool call individually: it judges, from the tool, its input, and the session content so far, whether the call is safe to execute or high-risk, and evaluates it to allow when judged safe and to deny when judged high-risk. A call the server cannot reach a judgement on evaluates to ask, or for some causes to deny, for example when the organization is out of credits or has reached a spend limit.

            - `BetaManagedAgentsReadToolConfig object`

              Configuration for the read tool.

              - `type: "read"`

              - `enabled: boolean`

              - `name: "read"`

              - `permission_policy: BetaManagedAgentsAlwaysAllowPolicy or BetaManagedAgentsAlwaysAskPolicy or BetaManagedAgentsAutoPolicy`

                Permission policy for tool execution.

                - `BetaManagedAgentsAlwaysAllowPolicy object`

                  Tool calls are automatically approved without user confirmation.

                - `BetaManagedAgentsAlwaysAskPolicy object`

                  Tool calls require user confirmation before execution.

                - `BetaManagedAgentsAutoPolicy object`

                  The server decides each tool call individually: it judges, from the tool, its input, and the session content so far, whether the call is safe to execute or high-risk, and evaluates it to allow when judged safe and to deny when judged high-risk. A call the server cannot reach a judgement on evaluates to ask, or for some causes to deny, for example when the organization is out of credits or has reached a spend limit.

            - `BetaManagedAgentsWriteToolConfig object`

              Configuration for the write tool.

              - `type: "write"`

              - `enabled: boolean`

              - `name: "write"`

              - `permission_policy: BetaManagedAgentsAlwaysAllowPolicy or BetaManagedAgentsAlwaysAskPolicy or BetaManagedAgentsAutoPolicy`

                Permission policy for tool execution.

                - `BetaManagedAgentsAlwaysAllowPolicy object`

                  Tool calls are automatically approved without user confirmation.

                - `BetaManagedAgentsAlwaysAskPolicy object`

                  Tool calls require user confirmation before execution.

                - `BetaManagedAgentsAutoPolicy object`

                  The server decides each tool call individually: it judges, from the tool, its input, and the session content so far, whether the call is safe to execute or high-risk, and evaluates it to allow when judged safe and to deny when judged high-risk. A call the server cannot reach a judgement on evaluates to ask, or for some causes to deny, for example when the organization is out of credits or has reached a spend limit.

            - `BetaManagedAgentsGlobToolConfig object`

              Configuration for the glob tool.

              - `type: "glob"`

              - `enabled: boolean`

              - `name: "glob"`

              - `permission_policy: BetaManagedAgentsAlwaysAllowPolicy or BetaManagedAgentsAlwaysAskPolicy or BetaManagedAgentsAutoPolicy`

                Permission policy for tool execution.

                - `BetaManagedAgentsAlwaysAllowPolicy object`

                  Tool calls are automatically approved without user confirmation.

                - `BetaManagedAgentsAlwaysAskPolicy object`

                  Tool calls require user confirmation before execution.

                - `BetaManagedAgentsAutoPolicy object`

                  The server decides each tool call individually: it judges, from the tool, its input, and the session content so far, whether the call is safe to execute or high-risk, and evaluates it to allow when judged safe and to deny when judged high-risk. A call the server cannot reach a judgement on evaluates to ask, or for some causes to deny, for example when the organization is out of credits or has reached a spend limit.

            - `BetaManagedAgentsGrepToolConfig object`

              Configuration for the grep tool.

              - `type: "grep"`

              - `enabled: boolean`

              - `name: "grep"`

              - `permission_policy: BetaManagedAgentsAlwaysAllowPolicy or BetaManagedAgentsAlwaysAskPolicy or BetaManagedAgentsAutoPolicy`

                Permission policy for tool execution.

                - `BetaManagedAgentsAlwaysAllowPolicy object`

                  Tool calls are automatically approved without user confirmation.

                - `BetaManagedAgentsAlwaysAskPolicy object`

                  Tool calls require user confirmation before execution.

                - `BetaManagedAgentsAutoPolicy object`

                  The server decides each tool call individually: it judges, from the tool, its input, and the session content so far, whether the call is safe to execute or high-risk, and evaluates it to allow when judged safe and to deny when judged high-risk. A call the server cannot reach a judgement on evaluates to ask, or for some causes to deny, for example when the organization is out of credits or has reached a spend limit.

            - `BetaManagedAgentsWebFetchToolConfig object`

              Configuration for the web_fetch tool.

              - `type: "web_fetch"`

              - `enabled: boolean`

              - `name: "web_fetch"`

              - `permission_policy: BetaManagedAgentsAlwaysAllowPolicy or BetaManagedAgentsAlwaysAskPolicy or BetaManagedAgentsAutoPolicy`

                Permission policy for tool execution.

                - `BetaManagedAgentsAlwaysAllowPolicy object`

                  Tool calls are automatically approved without user confirmation.

                - `BetaManagedAgentsAlwaysAskPolicy object`

                  Tool calls require user confirmation before execution.

                - `BetaManagedAgentsAutoPolicy object`

                  The server decides each tool call individually: it judges, from the tool, its input, and the session content so far, whether the call is safe to execute or high-risk, and evaluates it to allow when judged safe and to deny when judged high-risk. A call the server cannot reach a judgement on evaluates to ask, or for some causes to deny, for example when the organization is out of credits or has reached a spend limit.

              - `url_sources: BetaManagedAgentsWebFetchURLSources or null`

                Which sources contribute URLs the tool may fetch, always in the object form. Null when not set, which allows every source.

                - `client_tool_results: BetaManagedAgentsWebFetchURLSourceToolFilter or null`

                  Which custom tools' results contribute URLs that may be fetched. Null when not set, which allows every custom tool's results.

                  - `BetaManagedAgentsWebFetchURLSourceAll object`

                    Every URL from this source may be fetched. This is the default.

                    - `type: "all"`

                  - `BetaManagedAgentsWebFetchURLSourceNone object`

                    This source contributes no URLs that may be fetched.

                    - `type: "none"`

                  - `BetaManagedAgentsWebFetchURLSourceOnly object`

                    Only the named tools' results contribute URLs that may be fetched.

                    - `type: "only"`

                    - `tools: array of BetaManagedAgentsWebFetchURLSourceToolReference`

                      The tools whose results contribute. Between 1 and 128 entries, each with a different name. An empty list is rejected; use "none" to allow no tool's results.

                      - `type: "tool_reference"`

                        Must be "tool_reference".

                      - `name: string`

                        Name of the tool. Compared exactly, so upper and lower case letters are different.

                        minLength: 1, maxLength: 128

                  - `BetaManagedAgentsWebFetchURLSourceExcept object`

                    Every tool's results contribute URLs that may be fetched, except the named tools' results.

                    - `type: "except"`

                    - `tools: array of BetaManagedAgentsWebFetchURLSourceToolReference`

                      The tools whose results do not contribute. Between 1 and 128 entries, each with a different name. An empty list is rejected; use "all" to leave out no tool's results.

                      - `type: "tool_reference"`

                        Must be "tool_reference".

                      - `name: string`

                        Name of the tool. Compared exactly, so upper and lower case letters are different.

                        minLength: 1, maxLength: 128

                - `server_tool_results: BetaManagedAgentsWebFetchURLSourceToolFilter or null`

                  Which of the web_search and web_fetch tools' results contribute URLs that may be fetched. Null when not set, which allows both.

                - `user_input: BetaManagedAgentsWebFetchURLSourceUserInput or null`

                  Whether URLs in the text of user messages may be fetched. Null when not set, which allows them.

                  - `BetaManagedAgentsWebFetchURLSourceAll object`

                    Every URL from this source may be fetched. This is the default.

                  - `BetaManagedAgentsWebFetchURLSourceNone object`

                    This source contributes no URLs that may be fetched.

              - `allowed_domains: optional array of string`

              - `blocked_domains: optional array of string`

              - `max_content_tokens: optional number or null`

                format: int32

            - `BetaManagedAgentsWebSearchToolConfig object`

              Configuration for the web_search tool.

              - `type: "web_search"`

              - `enabled: boolean`

              - `name: "web_search"`

              - `permission_policy: BetaManagedAgentsAlwaysAllowPolicy or BetaManagedAgentsAlwaysAskPolicy or BetaManagedAgentsAutoPolicy`

                Permission policy for tool execution.

                - `BetaManagedAgentsAlwaysAllowPolicy object`

                  Tool calls are automatically approved without user confirmation.

                - `BetaManagedAgentsAlwaysAskPolicy object`

                  Tool calls require user confirmation before execution.

                - `BetaManagedAgentsAutoPolicy object`

                  The server decides each tool call individually: it judges, from the tool, its input, and the session content so far, whether the call is safe to execute or high-risk, and evaluates it to allow when judged safe and to deny when judged high-risk. A call the server cannot reach a judgement on evaluates to ask, or for some causes to deny, for example when the organization is out of credits or has reached a spend limit.

              - `allowed_domains: optional array of string`

              - `blocked_domains: optional array of string`

              - `user_location: optional BetaManagedAgentsUserLocation or null`

                Approximate user location for search result localization.

                - `type: "approximate"`

                  Location precision. Only "approximate" is supported.

                - `city: optional string or null`

                  City name.

                  minLength: 1, maxLength: 255

                - `country: optional string or null`

                  Two-letter ISO 3166-1 country code, uppercase.

                  pattern: ^[A-Z]{2}$

                - `region: optional string or null`

                  Region or state name.

                  minLength: 1, maxLength: 255

                - `timezone: optional string or null`

                  IANA timezone identifier, e.g. "America/Los_Angeles".

                  minLength: 1, maxLength: 255

          - `default_config: BetaManagedAgentsAgentToolsetDefaultConfig`

            Resolved default configuration for agent tools.

            - `enabled: boolean`

            - `permission_policy: BetaManagedAgentsAlwaysAllowPolicy or BetaManagedAgentsAlwaysAskPolicy or BetaManagedAgentsAutoPolicy`

              Permission policy for tool execution.

              - `BetaManagedAgentsAlwaysAllowPolicy object`

                Tool calls are automatically approved without user confirmation.

              - `BetaManagedAgentsAlwaysAskPolicy object`

                Tool calls require user confirmation before execution.

              - `BetaManagedAgentsAutoPolicy object`

                The server decides each tool call individually: it judges, from the tool, its input, and the session content so far, whether the call is safe to execute or high-risk, and evaluates it to allow when judged safe and to deny when judged high-risk. A call the server cannot reach a judgement on evaluates to ask, or for some causes to deny, for example when the organization is out of credits or has reached a spend limit.

        - `BetaManagedAgentsMCPToolset object`

          - `type: "mcp_toolset"`

          - `configs: array of BetaManagedAgentsMCPToolConfig`

            - `enabled: boolean`

            - `name: string`

            - `permission_policy: BetaManagedAgentsAlwaysAllowPolicy or BetaManagedAgentsAlwaysAskPolicy or BetaManagedAgentsAutoPolicy`

              Permission policy for tool execution.

              - `BetaManagedAgentsAlwaysAllowPolicy object`

                Tool calls are automatically approved without user confirmation.

              - `BetaManagedAgentsAlwaysAskPolicy object`

                Tool calls require user confirmation before execution.

              - `BetaManagedAgentsAutoPolicy object`

                The server decides each tool call individually: it judges, from the tool, its input, and the session content so far, whether the call is safe to execute or high-risk, and evaluates it to allow when judged safe and to deny when judged high-risk. A call the server cannot reach a judgement on evaluates to ask, or for some causes to deny, for example when the organization is out of credits or has reached a spend limit.

          - `default_config: BetaManagedAgentsMCPToolsetDefaultConfig`

            Resolved default configuration for all tools from an MCP server.

            - `enabled: boolean`

            - `permission_policy: BetaManagedAgentsAlwaysAllowPolicy or BetaManagedAgentsAlwaysAskPolicy or BetaManagedAgentsAutoPolicy`

              Permission policy for tool execution.

              - `BetaManagedAgentsAlwaysAllowPolicy object`

                Tool calls are automatically approved without user confirmation.

              - `BetaManagedAgentsAlwaysAskPolicy object`

                Tool calls require user confirmation before execution.

              - `BetaManagedAgentsAutoPolicy object`

                The server decides each tool call individually: it judges, from the tool, its input, and the session content so far, whether the call is safe to execute or high-risk, and evaluates it to allow when judged safe and to deny when judged high-risk. A call the server cannot reach a judgement on evaluates to ask, or for some causes to deny, for example when the organization is out of credits or has reached a spend limit.

          - `mcp_server_name: string`

        - `BetaManagedAgentsCustomTool object`

          A custom tool as returned in API responses.

          - `type: "custom"`

          - `description: string`

          - `input_schema: BetaManagedAgentsCustomToolInputSchema`

            JSON Schema for custom tool input parameters.

            - `type: "object"`

            - `properties: optional map[unknown] or null`

            - `required: optional array of string or null`

          - `name: string`

          - `permission_policy: optional BetaManagedAgentsAlwaysAllowPolicy or BetaManagedAgentsAlwaysAskPolicy or BetaManagedAgentsAutoPolicy`

            Permission policy for this tool. Can be absent when none was set, which means always_allow.

            - `BetaManagedAgentsAlwaysAllowPolicy object`

              Tool calls are automatically approved without user confirmation.

            - `BetaManagedAgentsAlwaysAskPolicy object`

              Tool calls require user confirmation before execution.

            - `BetaManagedAgentsAutoPolicy object`

              The server decides each tool call individually: it judges, from the tool, its input, and the session content so far, whether the call is safe to execute or high-risk, and evaluates it to allow when judged safe and to deny when judged high-risk. A call the server cannot reach a judgement on evaluates to ask, or for some causes to deny, for example when the organization is out of credits or has reached a spend limit.

        - `BetaManagedAgentsMemoryToolset20261030 object`

          The memory toolset of an agent, with every default filled in.

          - `type: "memory_toolset_20261030"`

          - `configs: array of BetaManagedAgentsMemoryToolConfig`

            The entries the request sent, in its order. Empty if it sent none.

            - `type: BetaManagedAgentsMemoryToolName`

              The same value as `name`.

              - `"memory_list"`

              - `"memory_read"`

              - `"memory_search"`

              - `"memory_write"`

              - `"memory_str_replace"`

              - `"memory_append"`

              - `"memory_delete"`

            - `enabled: boolean`

            - `name: BetaManagedAgentsMemoryToolName`

              Memory tool identifier. `memory_list`, `memory_read` and `memory_search` read. `memory_write`, `memory_str_replace`, `memory_append` and `memory_delete` write.

            - `permission_policy: BetaManagedAgentsAlwaysAllowPolicy or BetaManagedAgentsAlwaysAskPolicy or BetaManagedAgentsAutoPolicy`

              Permission policy for tool execution.

              - `BetaManagedAgentsAlwaysAllowPolicy object`

                Tool calls are automatically approved without user confirmation.

              - `BetaManagedAgentsAlwaysAskPolicy object`

                Tool calls require user confirmation before execution.

              - `BetaManagedAgentsAutoPolicy object`

                The server decides each tool call individually: it judges, from the tool, its input, and the session content so far, whether the call is safe to execute or high-risk, and evaluates it to allow when judged safe and to deny when judged high-risk. A call the server cannot reach a judgement on evaluates to ask, or for some causes to deny, for example when the organization is out of credits or has reached a spend limit.

          - `default_config: BetaManagedAgentsAgentToolsetDefaultConfig`

            Resolved default configuration for agent tools.

      - `version: number`

        Version of the agent the snapshot was taken from.

        format: int32

  - `archived_at: string or null`

    When the thread was archived. Null if not archived.

    format: date-time

  - `created_at: string`

    When the thread was created.

    format: date-time

  - `parent_thread_id: string or null`

    Parent thread that spawned this thread. Null for the primary thread.

    pattern: ^sthr_(local_)?01[1-9A-HJ-NP-Za-km-z]{22}$

  - `session_id: string`

    The session this thread belongs to.

  - `stats: BetaManagedAgentsSessionThreadStats or null`

    Timing statistics for this thread. Null until the thread first runs.

    - `active_seconds: optional number`

      Cumulative time in seconds the thread spent actively running. Excludes idle time.

      format: double

    - `duration_seconds: optional number`

      Elapsed time since thread creation in seconds. For archived threads, frozen at the final update.

      format: double

    - `startup_seconds: optional number`

      Time in seconds for the thread to begin running. Zero for child threads, which start immediately.

      format: double

  - `status: BetaManagedAgentsSessionThreadStatus`

    Current execution status of the thread.

    - `"running"`

    - `"idle"`

    - `"rescheduling"`

    - `"terminated"`

  - `updated_at: string`

    When the thread was last updated.

    format: date-time

  - `usage: BetaManagedAgentsSessionThreadUsage or null`

    Cumulative token usage for this thread. Null until the thread first runs.

    - `active_seconds: optional number`

      Cumulative time in seconds this thread spent in running status. Equal to `stats.active_seconds`; surfaced here so a thread's usage carries every quantity its cost is priced on.

      format: double

    - `cache_creation: optional BetaManagedAgentsCacheCreationUsage`

      Tokens used to create prompt cache entries, broken down by cache TTL.

      - `ephemeral_1h_input_tokens: optional number`

        Tokens used to create 1-hour ephemeral cache entries.

        format: int64

      - `ephemeral_5m_input_tokens: optional number`

        Tokens used to create 5-minute ephemeral cache entries.

        format: int64

    - `cache_read_input_tokens: optional number`

      Total tokens read from prompt cache.

      format: int64

    - `input_tokens: optional number`

      Total input tokens consumed across all turns.

      format: int64

    - `list_cost: optional BetaMonetaryAmount or null`

      Cumulative list cost of this thread across all turns, priced at public list rates. Absent until cost tracking is available for the thread. Each figure is rounded to the nearest cent independently and the session's aggregate `usage.list_cost` additionally includes session runtime, so per-thread costs do not sum exactly to the session figure; the session figure is authoritative and is what a budget is enforced against.

      - `amount: string`

        Amount in minor units of the currency, as an integer decimal string with no leading zeros: "2500" is $25.00 and "50" is fifty cents. A string rather than a number so no float rounding is ever applied.

        maxLength: 19, pattern: ^(0|[1-9]\d*)$

      - `currency: BetaCurrency`

        Uppercase ISO-4217 currency code. `USD` is the only currency currently supported; the accepted set is closed and grows only when a new currency is priced.

    - `output_tokens: optional number`

      Total output tokens generated across all turns.

      format: int64

    - `server_tool_use: optional BetaManagedAgentsServerToolUsage or null`

      Cumulative server-executed tool usage across all turns of this thread. Absent until server-tool tracking is available for the thread.

      - `web_fetch_requests: optional number`

        Number of server-executed web fetch requests.

        format: int32

      - `web_search_requests: optional number`

        Number of server-executed web search requests.

        format: int32

## Example

```bash
curl https://bedrock.$AWS_REGION.amazonaws.com/anthropic/v1/sessions/$SESSION_ID/threads/$THREAD_ID \
    -H 'anthropic-version: 2026-10-21' \
    -H 'anthropic-beta: managed-agents-2026-04-01' \
    --aws-sigv4 "aws:amz:$AWS_REGION:bedrock" \
    --user "$AWS_ACCESS_KEY_ID:$AWS_SECRET_ACCESS_KEY" \
    -H "x-amz-security-token: $AWS_SESSION_TOKEN"
```

### Response (200)

```json
{
  "id": "sthr_011CZkZVWa6oJjw1rgXZpnBt",
  "agent": {
    "id": "agent_011CZkYqphY8vELVzwCUpqiQ",
    "description": "A focused research subagent.",
    "mcp_servers": [],
    "model": {
      "id": "us.anthropic.claude-sonnet-5-5",
      "effort": {
        "type": "low"
      },
      "inference_geo": "inference_geo",
      "speed": "standard"
    },
    "name": "Researcher",
    "skills": [],
    "system": "You are a research subagent that gathers and summarises sources for the coordinating agent.",
    "tools": [
      {
        "configs": [],
        "default_config": {
          "enabled": true,
          "permission_policy": {
            "type": "always_ask"
          }
        },
        "type": "agent_toolset_20260401"
      }
    ],
    "type": "agent",
    "version": 1
  },
  "archived_at": null,
  "created_at": "2026-03-15T10:00:00Z",
  "parent_thread_id": null,
  "session_id": "sesn_011CZkZAtmR3yMPDzynEDxu7",
  "stats": {
    "active_seconds": 0,
    "duration_seconds": 0,
    "startup_seconds": 0
  },
  "status": "idle",
  "type": "session_thread",
  "updated_at": "2026-03-15T10:00:00Z",
  "usage": {
    "active_seconds": 0,
    "cache_creation": {
      "ephemeral_1h_input_tokens": 0,
      "ephemeral_5m_input_tokens": 0
    },
    "cache_read_input_tokens": 0,
    "input_tokens": 0,
    "list_cost": {
      "amount": "2500",
      "currency": "USD"
    },
    "output_tokens": 0,
    "server_tool_use": {
      "web_fetch_requests": 0,
      "web_search_requests": 3
    }
  }
}
```