---
title: Get Session Thread
url: https://platform.claude.com/docs/en/api/beta/sessions/threads/retrieve
---

# Get Session Thread

See the [Amazon Bedrock version](/docs/en/api/http/beta/bedrock/sessions/threads/retrieve.md) of this page.

**GET** `/v1/sessions/{session_id}/threads/{thread_id}`

Get Session Thread

## Path parameters

- `session_id: string`

- `thread_id: string`

## Headers

- `"anthropic-version": optional string`

  The version of the Claude API you want to use.

  Read more about versioning and our version history [here](https://platform.claude.com/docs/en/api/versioning?sdk=http).

- `"anthropic-beta": optional array of AnthropicBeta`

  This endpoint is in beta: requests must send `managed-agents-2026-04-01` in this header.

  - `string`

  - `"computer-use-2024-10-22"`

  - `"computer-use-2025-01-24"`

  - `"output-128k-2025-02-19"`

  - `"mcp-client-2025-04-04"`

  - `"mcp-client-2025-11-20"`

  - `"dev-full-thinking-2025-05-14"`

  - `"interleaved-thinking-2025-05-14"`

  - `"code-execution-2025-05-22"`

  - `"context-1m-2025-08-07"`

  - `"context-management-2025-06-27"`

  - `"model-context-window-exceeded-2025-08-26"`

  - `"fast-mode-2026-02-01"`

  - `"output-300k-2026-03-24"`

  - `"user-profiles-2026-03-24"`

  - `"user-profiles-2026-08-18"`

  - `"user-profiles-2026-09-04"`

  - `"advisor-tool-2026-03-01"`

  - `"managed-agents-2026-04-01"`

  - `"dreaming-2026-04-21"`

  - `"thinking-token-count-2026-05-13"`

  - `"server-side-fallback-2026-06-01"`

  - `"server-side-fallback-2026-07-01"`

  - `"fallback-credit-2026-06-01"`

  - `"fallback-credit-2026-07-01"`

  - `"agent-memory-2026-07-22"`

  - `"mid-conversation-tool-changes-2026-07-01"`

  - `"compact-2026-01-12"`

  - `"computer-use-2025-11-24"`

  - `"mcp-tunnels-2026-06-22"`

  - `"structured-outputs-2025-11-13"`

  - `"task-budgets-2026-03-13"`

  - `"thinking-display-updates-2026-08-18"`

  - `"mid-conversation-output-config-2026-07-01"`

  - `"thinking-binding-controls-2026-08-01"`

  - `"mid-conversation-system-clear-at-2026-08-21"`

  - `"compact-2026-09-04"`

  - `"inline-tools-2026-09-15"`

  - `"mcp-client-2026-09-15"`

  - `"ce-plugins-2026-09-01"`

  - `"spend-limit-reads-2026-09-26"`

  - `"telemetry-destinations-2026-08-11"`

  - `"webhooks-2026-10-07"`

  - `"admin-user-sign-out-2026-10-08"`

  - `"message-threads-2026-08-12"`

  - `"analytics-usage-cost-2026-08-24"`

  - `"experimental-claude-tag-2026-10-21"`

  - `"admin-ip-allowlist-2026-10-22"`

  - `"ce-claude-code-managed-settings-2026-10-06"`

  - `"ce-connectors-2026-09-16"`

  - `"ce-project-tags-2026-10-09"`

  - `"efs-2026-10-01"`

  - `"google-managed-data-controls-2026-09-01"`

  - `"mcp-client-2026-11-21"`

  - `"platform-efs-attestation-2026-11-05"`

  - `"resumption-2026-10-08"`

  - `"thinking-display-titles-2026-12-01"`

  - `"user-profiles-billing-2026-10-01"`

- `"anthropic-workspace-id": optional string`

  Optional header to select the Workspace for this request. The value is a Workspace ID (for example, `wrkspc_011CZkZaBF1tNoB5wlCeusgy`).

  Only needed for credentials that can act on more than one Workspace. A credential that belongs to a specific Workspace may omit it; if sent, it must match that Workspace.

## Returns

- `BetaManagedAgentsSessionThread object`

  An execution thread within a `session`. Each session has one primary thread plus zero or more child threads.

  - `type: "session_thread"`

  - `id: string`

    Unique identifier for this thread.

  - `agent: BetaManagedAgentsSessionThreadAgent or BetaManagedAgentsAdvisor or BetaManagedAgentsInlineAgent`

    Resolved agent definition for this thread. Snapshot of the agent at thread creation time.

    - `BetaManagedAgentsSessionThreadAgent object`

      Resolved `agent` definition for a single `session_thread`. Snapshot of the agent at thread creation time. The multiagent roster is not repeated here; read it from `Session.agent`.

      - `type: "agent"`

      - `id: string`

      - `description: string or null`

      - `execution_identity: BetaManagedAgentsExecutionIdentity`

        Execution principal snapshotted from the agent at session creation. Always present; `{"type": "service_account"}` when runs carry no customer-named principal.

        - `BetaManagedAgentsAWSRoleExecutionIdentity object`

          An AWS IAM role principal as returned in API responses.

          - `type: "aws_role"`

          - `role_arn: string`

            The IAM role's ARN.

        - `BetaManagedAgentsServiceAccountExecutionIdentity object`

          The Anthropic-managed service account as returned in API responses.

          - `type: "service_account"`

      - `mcp_servers: array of BetaManagedAgentsMCPServerURLDefinition`

        - `type: "url"`

        - `name: string`

        - `url: string`

      - `model: BetaManagedAgentsModelConfig`

        Model identifier and configuration.

        - `id: BetaManagedAgentsModel`

          The model that will power your agent.

          See [models](https://docs.anthropic.com/en/docs/models-overview) for additional details and options.

          - `"claude-opus-5-6"`

            Powerful intelligence for coding, knowledge work, and long-running agents

          - `"claude-sonnet-5-6"`

            Efficient model for coding and agents

          - `"claude-fable-5-2"`

            Built for the most ambitious work in coding, enterprise workflows, and the sciences

          - `"claude-haiku-5-5"`

            Fastest model for high-volume, real-time tasks

          - `"claude-sonnet-5-5"`

            Efficient model for coding and agents

          - `"claude-opus-5-5"`

            Powerful intelligence for coding, knowledge work, and long-running agents

          - `"claude-fable-5-1"`

            Frontier intelligence for ambitious tasks across coding, scientific discovery, and enterprise workflows

          - `"claude-sonnet-5"`

            Efficient model for coding and agents

          - `"claude-fable-5"`

            Next generation of intelligence for the hardest knowledge work and coding problems

          - `"claude-opus-5"`

            Powerful intelligence for long-running agents and coding

          - `"claude-opus-4-8"`

            Powerful intelligence for long-running agents and coding

          - `"claude-opus-4-7"`

            Powerful intelligence for long-running agents and coding

          - `"claude-opus-4-6"`

            Powerful intelligence for long-running agents and coding

          - `"claude-sonnet-4-6"`

            Best combination of speed and intelligence

          - `"claude-haiku-4-5"`

          - `"claude-haiku-4-5-20251001"`

          - `"claude-opus-4-5"`

            **Deprecated**: Will reach end-of-life on January 22, 2027. Please migrate to claude-opus-5-5. Visit https://docs.anthropic.com/en/docs/resources/model-deprecations for more information.

            Powerful intelligence for long-running agents and coding

          - `"claude-opus-4-5-20251101"`

            **Deprecated**: Will reach end-of-life on January 22, 2027. Please migrate to claude-opus-5-5. Visit https://docs.anthropic.com/en/docs/resources/model-deprecations for more information.

            Powerful intelligence for long-running agents and coding

          - `string`

        - `effort: optional BetaManagedAgentsEffortLow or BetaManagedAgentsEffortMedium or BetaManagedAgentsEffortHigh or 2 more`

          How hard Claude works on each inference call. One of `low`, `medium`, `high`, `xhigh`, `max`. Always present; resolved to the per-model default at save time when not supplied.

          - `BetaManagedAgentsEffortLow object`

            Low effort. Favors latency over reasoning depth.

            - `type: "low"`

          - `BetaManagedAgentsEffortMedium object`

            Medium effort. Balances latency and reasoning depth.

            - `type: "medium"`

          - `BetaManagedAgentsEffortHigh object`

            High effort. Favors reasoning depth.

            - `type: "high"`

          - `BetaManagedAgentsEffortXHigh object`

            Extra-high effort. Not all models accept this level.

            - `type: "xhigh"`

          - `BetaManagedAgentsEffortMax object`

            Maximum effort. Favors reasoning depth over latency.

            - `type: "max"`

        - `inference_geo: optional string`

          Geographic region for model inference. When unset, requests fall through to the workspace's default_inference_geo.

        - `speed: optional "standard" or "fast"`

          Inference speed mode. `fast` provides significantly faster output token generation at premium pricing. Defaults to `standard`. Not all models support `fast`; invalid combinations are rejected at create time.

          - `"standard"`

          - `"fast"`

      - `name: string`

      - `skills: array of BetaManagedAgentsAnthropicSkill or BetaManagedAgentsCustomSkill`

        - `BetaManagedAgentsAnthropicSkill object`

          A resolved Anthropic-managed skill.

          - `type: "anthropic"`

          - `skill_id: string`

          - `version: string`

        - `BetaManagedAgentsCustomSkill object`

          A resolved user-created custom skill.

          - `type: "custom"`

          - `skill_id: string`

          - `version: string`

      - `system: string or null`

      - `tools: array of BetaManagedAgentsAgentToolset20260401 or BetaManagedAgentsMCPToolset or BetaManagedAgentsCustomTool`

        - `BetaManagedAgentsAgentToolset20260401 object`

          - `type: "agent_toolset_20260401"`

          - `configs: array of BetaManagedAgentsAgentToolConfig`

            - `BetaManagedAgentsBashToolConfig object`

              Configuration for the bash tool.

              - `type: "bash"`

              - `enabled: boolean`

              - `name: "bash"`

              - `permission_policy: BetaManagedAgentsAlwaysAllowPolicy or BetaManagedAgentsAlwaysAskPolicy or BetaManagedAgentsAutoPolicy`

                Permission policy for tool execution.

                - `BetaManagedAgentsAlwaysAllowPolicy object`

                  Tool calls are automatically approved without user confirmation.

                  - `type: "always_allow"`

                - `BetaManagedAgentsAlwaysAskPolicy object`

                  Tool calls require user confirmation before execution.

                  - `type: "always_ask"`

                - `BetaManagedAgentsAutoPolicy object`

                  The server decides each tool call individually: it judges, from the tool, its input, and the session content so far, whether the call is safe to execute or high-risk, and evaluates it to allow when judged safe and to deny when judged high-risk. A call the server cannot reach a judgement on evaluates to ask, or for some causes to deny, for example when the organization is out of credits or has reached a spend limit.

                  - `type: "auto"`

            - `BetaManagedAgentsEditToolConfig object`

              Configuration for the edit tool.

              - `type: "edit"`

              - `enabled: boolean`

              - `name: "edit"`

              - `permission_policy: BetaManagedAgentsAlwaysAllowPolicy or BetaManagedAgentsAlwaysAskPolicy or BetaManagedAgentsAutoPolicy`

                Permission policy for tool execution.

                - `BetaManagedAgentsAlwaysAllowPolicy object`

                  Tool calls are automatically approved without user confirmation.

                - `BetaManagedAgentsAlwaysAskPolicy object`

                  Tool calls require user confirmation before execution.

                - `BetaManagedAgentsAutoPolicy object`

                  The server decides each tool call individually: it judges, from the tool, its input, and the session content so far, whether the call is safe to execute or high-risk, and evaluates it to allow when judged safe and to deny when judged high-risk. A call the server cannot reach a judgement on evaluates to ask, or for some causes to deny, for example when the organization is out of credits or has reached a spend limit.

            - `BetaManagedAgentsReadToolConfig object`

              Configuration for the read tool.

              - `type: "read"`

              - `enabled: boolean`

              - `name: "read"`

              - `permission_policy: BetaManagedAgentsAlwaysAllowPolicy or BetaManagedAgentsAlwaysAskPolicy or BetaManagedAgentsAutoPolicy`

                Permission policy for tool execution.

                - `BetaManagedAgentsAlwaysAllowPolicy object`

                  Tool calls are automatically approved without user confirmation.

                - `BetaManagedAgentsAlwaysAskPolicy object`

                  Tool calls require user confirmation before execution.

                - `BetaManagedAgentsAutoPolicy object`

                  The server decides each tool call individually: it judges, from the tool, its input, and the session content so far, whether the call is safe to execute or high-risk, and evaluates it to allow when judged safe and to deny when judged high-risk. A call the server cannot reach a judgement on evaluates to ask, or for some causes to deny, for example when the organization is out of credits or has reached a spend limit.

            - `BetaManagedAgentsWriteToolConfig object`

              Configuration for the write tool.

              - `type: "write"`

              - `enabled: boolean`

              - `name: "write"`

              - `permission_policy: BetaManagedAgentsAlwaysAllowPolicy or BetaManagedAgentsAlwaysAskPolicy or BetaManagedAgentsAutoPolicy`

                Permission policy for tool execution.

                - `BetaManagedAgentsAlwaysAllowPolicy object`

                  Tool calls are automatically approved without user confirmation.

                - `BetaManagedAgentsAlwaysAskPolicy object`

                  Tool calls require user confirmation before execution.

                - `BetaManagedAgentsAutoPolicy object`

                  The server decides each tool call individually: it judges, from the tool, its input, and the session content so far, whether the call is safe to execute or high-risk, and evaluates it to allow when judged safe and to deny when judged high-risk. A call the server cannot reach a judgement on evaluates to ask, or for some causes to deny, for example when the organization is out of credits or has reached a spend limit.

            - `BetaManagedAgentsGlobToolConfig object`

              Configuration for the glob tool.

              - `type: "glob"`

              - `enabled: boolean`

              - `name: "glob"`

              - `permission_policy: BetaManagedAgentsAlwaysAllowPolicy or BetaManagedAgentsAlwaysAskPolicy or BetaManagedAgentsAutoPolicy`

                Permission policy for tool execution.

                - `BetaManagedAgentsAlwaysAllowPolicy object`

                  Tool calls are automatically approved without user confirmation.

                - `BetaManagedAgentsAlwaysAskPolicy object`

                  Tool calls require user confirmation before execution.

                - `BetaManagedAgentsAutoPolicy object`

                  The server decides each tool call individually: it judges, from the tool, its input, and the session content so far, whether the call is safe to execute or high-risk, and evaluates it to allow when judged safe and to deny when judged high-risk. A call the server cannot reach a judgement on evaluates to ask, or for some causes to deny, for example when the organization is out of credits or has reached a spend limit.

            - `BetaManagedAgentsGrepToolConfig object`

              Configuration for the grep tool.

              - `type: "grep"`

              - `enabled: boolean`

              - `name: "grep"`

              - `permission_policy: BetaManagedAgentsAlwaysAllowPolicy or BetaManagedAgentsAlwaysAskPolicy or BetaManagedAgentsAutoPolicy`

                Permission policy for tool execution.

                - `BetaManagedAgentsAlwaysAllowPolicy object`

                  Tool calls are automatically approved without user confirmation.

                - `BetaManagedAgentsAlwaysAskPolicy object`

                  Tool calls require user confirmation before execution.

                - `BetaManagedAgentsAutoPolicy object`

                  The server decides each tool call individually: it judges, from the tool, its input, and the session content so far, whether the call is safe to execute or high-risk, and evaluates it to allow when judged safe and to deny when judged high-risk. A call the server cannot reach a judgement on evaluates to ask, or for some causes to deny, for example when the organization is out of credits or has reached a spend limit.

            - `BetaManagedAgentsWebFetchToolConfig object`

              Configuration for the web_fetch tool.

              - `type: "web_fetch"`

              - `enabled: boolean`

              - `name: "web_fetch"`

              - `permission_policy: BetaManagedAgentsAlwaysAllowPolicy or BetaManagedAgentsAlwaysAskPolicy or BetaManagedAgentsAutoPolicy`

                Permission policy for tool execution.

                - `BetaManagedAgentsAlwaysAllowPolicy object`

                  Tool calls are automatically approved without user confirmation.

                - `BetaManagedAgentsAlwaysAskPolicy object`

                  Tool calls require user confirmation before execution.

                - `BetaManagedAgentsAutoPolicy object`

                  The server decides each tool call individually: it judges, from the tool, its input, and the session content so far, whether the call is safe to execute or high-risk, and evaluates it to allow when judged safe and to deny when judged high-risk. A call the server cannot reach a judgement on evaluates to ask, or for some causes to deny, for example when the organization is out of credits or has reached a spend limit.

              - `url_sources: BetaManagedAgentsWebFetchURLSources or null`

                Which sources contribute URLs the tool may fetch, always in the object form. Null when not set, which allows every source.

                - `client_tool_results: BetaManagedAgentsWebFetchURLSourceToolFilter or null`

                  Which custom tools' results contribute URLs that may be fetched. Null when not set, which allows every custom tool's results.

                  - `BetaManagedAgentsWebFetchURLSourceAll object`

                    Every URL from this source may be fetched. This is the default.

                    - `type: "all"`

                  - `BetaManagedAgentsWebFetchURLSourceNone object`

                    This source contributes no URLs that may be fetched.

                    - `type: "none"`

                  - `BetaManagedAgentsWebFetchURLSourceOnly object`

                    Only the named tools' results contribute URLs that may be fetched.

                    - `type: "only"`

                    - `tools: array of BetaManagedAgentsWebFetchURLSourceToolReference`

                      The tools whose results contribute. Between 1 and 128 entries, each with a different name. An empty list is rejected; use "none" to allow no tool's results.

                      - `type: "tool_reference"`

                        Must be "tool_reference".

                      - `name: string`

                        Name of the tool. Compared exactly, so upper and lower case letters are different.

                        minLength: 1, maxLength: 128

                  - `BetaManagedAgentsWebFetchURLSourceExcept object`

                    Every tool's results contribute URLs that may be fetched, except the named tools' results.

                    - `type: "except"`

                    - `tools: array of BetaManagedAgentsWebFetchURLSourceToolReference`

                      The tools whose results do not contribute. Between 1 and 128 entries, each with a different name. An empty list is rejected; use "all" to leave out no tool's results.

                      - `type: "tool_reference"`

                        Must be "tool_reference".

                      - `name: string`

                        Name of the tool. Compared exactly, so upper and lower case letters are different.

                        minLength: 1, maxLength: 128

                - `server_tool_results: BetaManagedAgentsWebFetchURLSourceToolFilter or null`

                  Which of the web_search and web_fetch tools' results contribute URLs that may be fetched. Null when not set, which allows both.

                - `user_input: BetaManagedAgentsWebFetchURLSourceUserInput or null`

                  Whether URLs in the text of user messages may be fetched. Null when not set, which allows them.

                  - `BetaManagedAgentsWebFetchURLSourceAll object`

                    Every URL from this source may be fetched. This is the default.

                  - `BetaManagedAgentsWebFetchURLSourceNone object`

                    This source contributes no URLs that may be fetched.

              - `allowed_domains: optional array of string`

              - `blocked_domains: optional array of string`

              - `max_content_tokens: optional number or null`

                format: int32

            - `BetaManagedAgentsWebSearchToolConfig object`

              Configuration for the web_search tool.

              - `type: "web_search"`

              - `enabled: boolean`

              - `name: "web_search"`

              - `permission_policy: BetaManagedAgentsAlwaysAllowPolicy or BetaManagedAgentsAlwaysAskPolicy or BetaManagedAgentsAutoPolicy`

                Permission policy for tool execution.

                - `BetaManagedAgentsAlwaysAllowPolicy object`

                  Tool calls are automatically approved without user confirmation.

                - `BetaManagedAgentsAlwaysAskPolicy object`

                  Tool calls require user confirmation before execution.

                - `BetaManagedAgentsAutoPolicy object`

                  The server decides each tool call individually: it judges, from the tool, its input, and the session content so far, whether the call is safe to execute or high-risk, and evaluates it to allow when judged safe and to deny when judged high-risk. A call the server cannot reach a judgement on evaluates to ask, or for some causes to deny, for example when the organization is out of credits or has reached a spend limit.

              - `allowed_domains: optional array of string`

              - `blocked_domains: optional array of string`

              - `user_location: optional BetaManagedAgentsUserLocation or null`

                Approximate user location for search result localization.

                - `type: "approximate"`

                  Location precision. Only "approximate" is supported.

                - `city: optional string or null`

                  City name.

                  minLength: 1, maxLength: 255

                - `country: optional string or null`

                  Two-letter ISO 3166-1 country code, uppercase.

                  pattern: ^[A-Z]{2}$

                - `region: optional string or null`

                  Region or state name.

                  minLength: 1, maxLength: 255

                - `timezone: optional string or null`

                  IANA timezone identifier, e.g. "America/Los_Angeles".

                  minLength: 1, maxLength: 255

          - `default_config: BetaManagedAgentsAgentToolsetDefaultConfig`

            Resolved default configuration for agent tools.

            - `enabled: boolean`

            - `permission_policy: BetaManagedAgentsAlwaysAllowPolicy or BetaManagedAgentsAlwaysAskPolicy or BetaManagedAgentsAutoPolicy`

              Permission policy for tool execution.

              - `BetaManagedAgentsAlwaysAllowPolicy object`

                Tool calls are automatically approved without user confirmation.

              - `BetaManagedAgentsAlwaysAskPolicy object`

                Tool calls require user confirmation before execution.

              - `BetaManagedAgentsAutoPolicy object`

                The server decides each tool call individually: it judges, from the tool, its input, and the session content so far, whether the call is safe to execute or high-risk, and evaluates it to allow when judged safe and to deny when judged high-risk. A call the server cannot reach a judgement on evaluates to ask, or for some causes to deny, for example when the organization is out of credits or has reached a spend limit.

        - `BetaManagedAgentsMCPToolset object`

          - `type: "mcp_toolset"`

          - `configs: array of BetaManagedAgentsMCPToolConfig`

            - `enabled: boolean`

            - `name: string`

            - `permission_policy: BetaManagedAgentsAlwaysAllowPolicy or BetaManagedAgentsAlwaysAskPolicy or BetaManagedAgentsAutoPolicy`

              Permission policy for tool execution.

              - `BetaManagedAgentsAlwaysAllowPolicy object`

                Tool calls are automatically approved without user confirmation.

              - `BetaManagedAgentsAlwaysAskPolicy object`

                Tool calls require user confirmation before execution.

              - `BetaManagedAgentsAutoPolicy object`

                The server decides each tool call individually: it judges, from the tool, its input, and the session content so far, whether the call is safe to execute or high-risk, and evaluates it to allow when judged safe and to deny when judged high-risk. A call the server cannot reach a judgement on evaluates to ask, or for some causes to deny, for example when the organization is out of credits or has reached a spend limit.

          - `default_config: BetaManagedAgentsMCPToolsetDefaultConfig`

            Resolved default configuration for all tools from an MCP server.

            - `enabled: boolean`

            - `permission_policy: BetaManagedAgentsAlwaysAllowPolicy or BetaManagedAgentsAlwaysAskPolicy or BetaManagedAgentsAutoPolicy`

              Permission policy for tool execution.

              - `BetaManagedAgentsAlwaysAllowPolicy object`

                Tool calls are automatically approved without user confirmation.

              - `BetaManagedAgentsAlwaysAskPolicy object`

                Tool calls require user confirmation before execution.

              - `BetaManagedAgentsAutoPolicy object`

                The server decides each tool call individually: it judges, from the tool, its input, and the session content so far, whether the call is safe to execute or high-risk, and evaluates it to allow when judged safe and to deny when judged high-risk. A call the server cannot reach a judgement on evaluates to ask, or for some causes to deny, for example when the organization is out of credits or has reached a spend limit.

          - `mcp_server_name: string`

        - `BetaManagedAgentsCustomTool object`

          A custom tool as returned in API responses.

          - `type: "custom"`

          - `description: string`

          - `input_schema: BetaManagedAgentsCustomToolInputSchema`

            JSON Schema for custom tool input parameters.

            - `type: "object"`

            - `properties: optional map[unknown] or null`

            - `required: optional array of string or null`

          - `name: string`

          - `permission_policy: optional BetaManagedAgentsAlwaysAllowPolicy or BetaManagedAgentsAlwaysAskPolicy or BetaManagedAgentsAutoPolicy`

            Permission policy for this tool. Can be absent when none was set, which means always_allow.

            - `BetaManagedAgentsAlwaysAllowPolicy object`

              Tool calls are automatically approved without user confirmation.

            - `BetaManagedAgentsAlwaysAskPolicy object`

              Tool calls require user confirmation before execution.

            - `BetaManagedAgentsAutoPolicy object`

              The server decides each tool call individually: it judges, from the tool, its input, and the session content so far, whether the call is safe to execute or high-risk, and evaluates it to allow when judged safe and to deny when judged high-risk. A call the server cannot reach a judgement on evaluates to ask, or for some causes to deny, for example when the organization is out of credits or has reached a spend limit.

      - `version: number`

        format: int32

    - `BetaManagedAgentsAdvisor object`

      Platform advisor roster entry: a model the session's primary thread may consult mid-turn.

      - `type: "advisor"`

      - `model: string`

        The advisor model id.

    - `BetaManagedAgentsInlineAgent object`

      An agent that has no Agent resource, and so no `id` or `version`. It is defined inline, in a workflow run's plan or when a session thread is spawned, and is not saved.

      - `type: "inline"`

      - `description: string or null`

      - `execution_identity: BetaManagedAgentsExecutionIdentity`

        The session's execution principal.

      - `mcp_servers: array of BetaManagedAgentsMCPServerURLDefinition`

        - `type: "url"`

        - `name: string`

        - `url: string`

      - `model: BetaManagedAgentsModelConfig`

        Model identifier and configuration.

      - `name: string`

        The name that the agent's definition gave, or one that the server assigned.

      - `skills: array of BetaManagedAgentsAnthropicSkill or BetaManagedAgentsCustomSkill`

        - `BetaManagedAgentsAnthropicSkill object`

          A resolved Anthropic-managed skill.

        - `BetaManagedAgentsCustomSkill object`

          A resolved user-created custom skill.

      - `system: string or null`

      - `tools: array of BetaManagedAgentsAgentToolset20260401 or BetaManagedAgentsMCPToolset or BetaManagedAgentsCustomTool`

        - `BetaManagedAgentsAgentToolset20260401 object`

        - `BetaManagedAgentsMCPToolset object`

        - `BetaManagedAgentsCustomTool object`

          A custom tool as returned in API responses.

  - `archived_at: string or null`

    When the thread was archived. Null if not archived.

    format: date-time

  - `created_at: string`

    When the thread was created.

    format: date-time

  - `parent_thread_id: string or null`

    Parent thread that spawned this thread. Null for the primary thread.

  - `session_id: string`

    The session this thread belongs to.

  - `stats: BetaManagedAgentsSessionThreadStats or null`

    Timing statistics for this thread. Null until the thread's first status transition.

    - `active_seconds: optional number`

      Cumulative time in seconds the thread spent actively running. Excludes idle time.

      format: double

    - `duration_seconds: optional number`

      Elapsed time since thread creation in seconds. For archived threads, frozen at the final update.

      format: double

    - `startup_seconds: optional number`

      Time in seconds for the thread to begin running. Zero for child threads, which start immediately.

      format: double

  - `status: BetaManagedAgentsSessionThreadStatus`

    Current execution status of the thread.

    - `"running"`

    - `"idle"`

    - `"rescheduling"`

    - `"terminated"`

  - `updated_at: string`

    When the thread was last updated.

    format: date-time

  - `usage: BetaManagedAgentsSessionThreadUsage or null`

    Cumulative token usage for this thread. Null until the thread's first idle transition.

    - `active_seconds: optional number`

      Cumulative time in seconds this thread spent in running status. Equal to `stats.active_seconds`; surfaced here so a thread's usage carries every quantity its cost is priced on.

      format: double

    - `cache_creation: optional BetaManagedAgentsCacheCreationUsage`

      Tokens used to create prompt cache entries, broken down by cache TTL.

      - `ephemeral_1h_input_tokens: optional number`

        Tokens used to create 1-hour ephemeral cache entries.

        format: int64

      - `ephemeral_5m_input_tokens: optional number`

        Tokens used to create 5-minute ephemeral cache entries.

        format: int64

    - `cache_read_input_tokens: optional number`

      Total tokens read from prompt cache.

      format: int64

    - `input_tokens: optional number`

      Total input tokens consumed across all turns.

      format: int64

    - `list_cost: optional BetaMonetaryAmount or null`

      Cumulative list cost of this thread across all turns, priced at public list rates. Absent until cost tracking is available for the thread. Each figure is rounded to the nearest cent independently and the session's aggregate `usage.list_cost` additionally includes session runtime, so per-thread costs do not sum exactly to the session figure; the session figure is authoritative and is what a budget is enforced against.

      - `amount: string`

        Amount in minor units of the currency, as an integer decimal string with no leading zeros: "2500" is $25.00 and "50" is fifty cents. A string rather than a number so no float rounding is ever applied.

        maxLength: 19, pattern: ^(0|[1-9]\d*)$

      - `currency: BetaCurrency`

        Uppercase ISO-4217 currency code. `USD` is the only currency currently supported; the accepted set is closed and grows only when a new currency is priced.

    - `output_tokens: optional number`

      Total output tokens generated across all turns.

      format: int64

    - `server_tool_use: optional BetaManagedAgentsServerToolUsage or null`

      Cumulative server-executed tool usage across all turns of this thread. Absent until server-tool tracking is available for the thread.

      - `web_fetch_requests: optional number`

        Number of server-executed web fetch requests.

        format: int32

      - `web_search_requests: optional number`

        Number of server-executed web search requests.

        format: int32

  - `workflow_run_id: string or null`

    Identifier of the workflow run that created the thread, or `null` for any other thread.

## Example

```bash
curl https://api.anthropic.com/v1/sessions/$SESSION_ID/threads/$THREAD_ID \
    -H 'anthropic-version: 2026-10-21' \
    -H 'anthropic-beta: managed-agents-2026-04-01' \
    -H "Authorization: Bearer $ANTHROPIC_API_KEY"
```

### Response (200)

```json
{
  "id": "sthr_011CZkZVWa6oJjw1rgXZpnBt",
  "agent": {
    "id": "agent_011CZkYqphY8vELVzwCUpqiQ",
    "description": "A focused research subagent.",
    "execution_identity": {
      "type": "service_account"
    },
    "mcp_servers": [],
    "model": {
      "id": "claude-opus-5-5",
      "effort": {
        "type": "low"
      },
      "inference_geo": "inference_geo",
      "speed": "standard"
    },
    "name": "Researcher",
    "skills": [],
    "system": "You are a research subagent that gathers and summarises sources for the coordinating agent.",
    "tools": [
      {
        "configs": [],
        "default_config": {
          "enabled": true,
          "permission_policy": {
            "type": "always_ask"
          }
        },
        "type": "agent_toolset_20260401"
      }
    ],
    "type": "agent",
    "version": 1
  },
  "archived_at": null,
  "created_at": "2026-03-15T10:00:00Z",
  "parent_thread_id": null,
  "session_id": "sesn_011CZkZAtmR3yMPDzynEDxu7",
  "stats": {
    "active_seconds": 0,
    "duration_seconds": 0,
    "startup_seconds": 0
  },
  "status": "idle",
  "type": "session_thread",
  "updated_at": "2026-03-15T10:00:00Z",
  "usage": {
    "active_seconds": 0,
    "cache_creation": {
      "ephemeral_1h_input_tokens": 0,
      "ephemeral_5m_input_tokens": 0
    },
    "cache_read_input_tokens": 0,
    "input_tokens": 0,
    "list_cost": {
      "amount": "2500",
      "currency": "USD"
    },
    "output_tokens": 0,
    "server_tool_use": {
      "web_fetch_requests": 0,
      "web_search_requests": 3
    }
  },
  "workflow_run_id": null
}
```

## Example (Claude Platform on AWS)

```bash
curl https://aws-external-anthropic.$AWS_REGION.api.aws/v1/sessions/$SESSION_ID/threads/$THREAD_ID \
    -H 'anthropic-version: 2026-10-21' \
    -H 'anthropic-beta: managed-agents-2026-04-01' \
    --aws-sigv4 "aws:amz:$AWS_REGION:aws-external-anthropic" \
    --user "$AWS_ACCESS_KEY_ID:$AWS_SECRET_ACCESS_KEY" \
    -H "x-amz-security-token: $AWS_SESSION_TOKEN" \
    -H "anthropic-workspace-id: $ANTHROPIC_AWS_WORKSPACE_ID"
```

## Example (Google Cloud, Anthropic managed)

```bash
curl https://claude.googleapis.com/v1/projects/$ANTHROPIC_GOOGLE_CLOUD_PROJECT/locations/global/workspaces/$ANTHROPIC_GOOGLE_CLOUD_WORKSPACE_ID/invoke/v1/sessions/$SESSION_ID/threads/$THREAD_ID \
    -H 'anthropic-version: 2026-10-21' \
    -H 'anthropic-beta: managed-agents-2026-04-01' \
    -H "Authorization: Bearer $(gcloud auth application-default print-access-token)"
```