---
title: Get Skill
url: https://platform.claude.com/docs/en/api/beta/skills/retrieve
---

# Get Skill

**GET** `/v1/skills/{skill_id}`

Get Skill

## Path parameters

- `skill_id: string`

  Unique identifier for the skill.

  The format and length of IDs may change over time.

## Headers

- `"anthropic-version": optional string`

  The version of the Claude API you want to use.

  Read more about versioning and our version history [here](https://platform.claude.com/docs/en/api/versioning?sdk=http).

- `"anthropic-beta": optional array of AnthropicBeta`

  Optional header to specify the beta version(s) you want to use.

  - `string`

  - `"computer-use-2024-10-22"`

  - `"computer-use-2025-01-24"`

  - `"output-128k-2025-02-19"`

  - `"mcp-client-2025-04-04"`

  - `"mcp-client-2025-11-20"`

  - `"dev-full-thinking-2025-05-14"`

  - `"interleaved-thinking-2025-05-14"`

  - `"code-execution-2025-05-22"`

  - `"context-1m-2025-08-07"`

  - `"context-management-2025-06-27"`

  - `"model-context-window-exceeded-2025-08-26"`

  - `"fast-mode-2026-02-01"`

  - `"output-300k-2026-03-24"`

  - `"user-profiles-2026-03-24"`

  - `"user-profiles-2026-08-18"`

  - `"user-profiles-2026-09-04"`

  - `"advisor-tool-2026-03-01"`

  - `"managed-agents-2026-04-01"`

  - `"dreaming-2026-04-21"`

  - `"thinking-token-count-2026-05-13"`

  - `"server-side-fallback-2026-06-01"`

  - `"server-side-fallback-2026-07-01"`

  - `"fallback-credit-2026-06-01"`

  - `"fallback-credit-2026-07-01"`

  - `"agent-memory-2026-07-22"`

  - `"mid-conversation-tool-changes-2026-07-01"`

  - `"compact-2026-01-12"`

  - `"computer-use-2025-11-24"`

  - `"mcp-tunnels-2026-06-22"`

  - `"structured-outputs-2025-11-13"`

  - `"task-budgets-2026-03-13"`

  - `"thinking-display-updates-2026-08-18"`

  - `"mid-conversation-output-config-2026-07-01"`

  - `"thinking-binding-controls-2026-08-01"`

  - `"mid-conversation-system-clear-at-2026-08-21"`

  - `"compact-2026-09-04"`

  - `"inline-tools-2026-09-15"`

  - `"mcp-client-2026-09-15"`

  - `"ce-plugins-2026-09-01"`

  - `"spend-limit-reads-2026-09-26"`

  - `"telemetry-destinations-2026-08-11"`

  - `"webhooks-2026-10-07"`

  - `"admin-user-sign-out-2026-10-08"`

  - `"message-threads-2026-08-12"`

  - `"analytics-usage-cost-2026-08-24"`

  - `"experimental-claude-tag-2026-10-21"`

  - `"admin-ip-allowlist-2026-10-22"`

  - `"ce-claude-code-managed-settings-2026-10-06"`

  - `"ce-connectors-2026-09-16"`

  - `"ce-project-tags-2026-10-09"`

  - `"efs-2026-10-01"`

  - `"google-managed-data-controls-2026-09-01"`

  - `"mcp-client-2026-11-21"`

  - `"platform-efs-attestation-2026-11-05"`

  - `"resumption-2026-10-08"`

  - `"thinking-display-titles-2026-12-01"`

  - `"user-profiles-billing-2026-10-01"`

- `"anthropic-workspace-id": optional string`

  Optional header to select the Workspace for this request. The value is a Workspace ID (for example, `wrkspc_011CZkZaBF1tNoB5wlCeusgy`).

  Only needed for credentials that can act on more than one Workspace. A credential that belongs to a specific Workspace may omit it; if sent, it must match that Workspace.

## Returns

- `BetaSkill object`

  - `type: "skill"`

    Object type.

    For Skills, this is always `"skill"`.

    default: skill

  - `id: string`

    Unique identifier for the skill.

    The format and length of IDs may change over time.

  - `created_at: string`

    ISO 8601 timestamp of when the skill was created.

    format: date-time

  - `display_name: string`

    Human-readable, single-line label for the Skill. Maximum 255 characters.
    Always set: derived from the SKILL.md frontmatter `name` when omitted at
    creation. Not unique.

  - `latest_version_id: string`

    ID of the newest Skill Version — what `latest` references resolve to. Always set: a Skill holds at least one version.

  - `source: BetaSkillSource`

    Where the Skill comes from.

    Possible values:

    * `"custom"`: authored by the platform user; private to their workspace
    * `"anthropic"`: published by Anthropic; shared and read-only
    * `"anthropic_example"`: Anthropic-published sample Skill
    * `"plugin"`: resolved from an installed plugin

    - `type: "custom" or "anthropic" or "anthropic_example" or "plugin"`

      Where the Skill comes from.

      Possible values:

      * `"custom"`: authored by the platform user; private to their workspace
      * `"anthropic"`: published by Anthropic; shared and read-only
      * `"anthropic_example"`: Anthropic-published sample Skill
      * `"plugin"`: resolved from an installed plugin

      - `"custom"`

      - `"anthropic"`

      - `"anthropic_example"`

      - `"plugin"`

  - `updated_at: string`

    ISO 8601 timestamp of when the skill was last updated.

    format: date-time

## Errors

Any method can also return the general [HTTP errors](https://platform.claude.com/docs/en/api/errors?sdk=http).

Each code below is the value of `error.details.error_code` in the response body.

- `claude_code_key_creator_not_member` (HTTP status 400)

  The API key belongs to the Claude Code workspace, and the user who created it is no longer a member of the organization or of that workspace.

- `organization_on_hold` (HTTP status 400)

  Anthropic has disabled the organization for trust and safety reasons. An organization disabled for any other reason, such as billing, does not get this code. `appeal_url`, when present, is where the organization can appeal.

## Example

```bash
curl https://api.anthropic.com/v1/skills/$SKILL_ID \
    -H 'anthropic-version: 2026-10-21' \
    -H "Authorization: Bearer $ANTHROPIC_API_KEY"
```

### Response (200)

```json
{
  "id": "skill_01JAbcdefghijklmnopqrstuvw",
  "created_at": "2024-10-30T23:58:27.427722Z",
  "display_name": "display_name",
  "latest_version_id": "latest_version_id",
  "source": {
    "type": "custom"
  },
  "type": "skill",
  "updated_at": "2024-10-30T23:58:27.427722Z"
}
```

## Example (Claude Platform on AWS)

```bash
curl https://aws-external-anthropic.$AWS_REGION.api.aws/v1/skills/$SKILL_ID \
    -H 'anthropic-version: 2026-10-21' \
    --aws-sigv4 "aws:amz:$AWS_REGION:aws-external-anthropic" \
    --user "$AWS_ACCESS_KEY_ID:$AWS_SECRET_ACCESS_KEY" \
    -H "x-amz-security-token: $AWS_SESSION_TOKEN" \
    -H "anthropic-workspace-id: $ANTHROPIC_AWS_WORKSPACE_ID"
```

## Example (Google Cloud, Anthropic managed)

```bash
curl https://claude.googleapis.com/v1/projects/$ANTHROPIC_GOOGLE_CLOUD_PROJECT/locations/global/workspaces/$ANTHROPIC_GOOGLE_CLOUD_WORKSPACE_ID/invoke/v1/skills/$SKILL_ID \
    -H 'anthropic-version: 2026-10-21' \
    -H "Authorization: Bearer $(gcloud auth application-default print-access-token)"
```

## Example (Microsoft Foundry)

```bash
curl https://$ANTHROPIC_FOUNDRY_RESOURCE.services.ai.azure.com/anthropic/v1/skills/$SKILL_ID \
    -H 'anthropic-version: 2026-10-21' \
    -H "api-key: $ANTHROPIC_FOUNDRY_API_KEY"
```