---
title: Get Skill Usage
url: https://platform.claude.com/docs/en/api/beta/organization/analytics/skills/list
---

# Get Skill Usage

**GET** `/v1/organizations/analytics/skills`

Get per-skill usage for a given day, with cursor-based pagination.

Returns skill usage metrics for the organization, sorted by skill name.
Use `group_by[]` to break usage out per member, per RBAC group, or per
product surface, and `filter[]` to scope results; the parameter
descriptions list the supported dimensions. Available to organizations
on a Claude Enterprise plan. Requires an API key with the
`read:analytics` scope.

## Query parameters

- `date: optional string`

  UTC date in YYYY-MM-DD format. The day to get skill usage for. Data is typically available with a 1-day lag (varies by query; the error for a too-recent date names the latest available day) and may be revised by a few percent over the following days. No earlier than 2026-01-01.

  format: date

- `ending_date: optional string`

  UTC date in YYYY-MM-DD format. End of the date range (exclusive); only valid with `starting_date`. Data is typically available with a 1-day lag (varies by query; the error for a too-recent date names the latest available day), so this can be at most today — which is also the default when omitted, resolved once when the first page is served and reused for the rest of the pagination sequence. At most 366 days after `starting_date`.

  format: date

- `"filter[]": optional array of string`

  Filters as `dimension:value`, e.g. `filter[]=rbac_group_id:{id}`. Repeat the param for OR within a dimension and across dimensions for AND. Supported dimensions on this endpoint: `product`, `rbac_group_id`, `share_status`, `skill_name`, `user_id`. Value forms: `product` is one of `chat_cowork_unified`, `chat`, `claude_code`, `cowork`, or `office_agent`; `rbac_group_id` takes the tagged id (`rbac_group_...`, as emitted in responses and by the spend-limits API) or a bare group UUID, and matches users who held the group at any point during each covered UTC day (time-of-usage attribution); `share_status` is one of `organization`, `private`, or `public`; `skill_name` matches case-insensitively; `user_id` takes a tagged user id (`user_...`), as emitted in responses. An unsupported dimension returns 400. At most 100 entries. `chat_cowork_unified` is accepted as a `product` value only where Chat and Cowork unified is available.

  maxItems: 100

- `"group_by[]": optional array of BetaAnalyticsSkillGroupBy`

  Dimensions to break results out by (e.g. `group_by[]=user_id`). Supported on this endpoint: `product`, `rbac_group_id`, `user_id`. Grouped rows carry the requested dimension values as additional fields and paginate like ungrouped responses via `next_page`; an unsupported dimension returns 400. `rbac_group_id` attributes a user to every group they held at any point during each covered UTC day, so grouped rows are not an exclusive partition and can sum above org-level totals. At most 100 entries.

  maxItems: 100

  - `"product"`

  - `"rbac_group_id"`

  - `"user_id"`

- `limit: optional number`

  Number of results per page (1-1000, default 100).

  minimum: 1, maximum: 1000

- `order: optional BetaAnalyticsOrder`

  Sort direction: `asc` or `desc`. Defaults to `asc` for the endpoint's sort column and to `desc` when `order_by` names a metric (a top-N ranking). Applies to `order_by`, or to the endpoint's default sort field when `order_by` is omitted.

  - `"asc"`

  - `"desc"`

- `order_by: optional string`

  Sort field. Supported on this endpoint: `skill_name`, `attributed_list_price`, `distinct_user_count`, `estimated_overage_spend`, `invocation_count`. An unsupported value returns 400. The default is `skill_name`. Sending it, or `order` without `order_by`, returns 400 if the request also has `group_by[]` or a filter on `product`, `rbac_group_id`, or `user_id`.

- `page: optional string`

  Opaque cursor from a previous response's `next_page` field.

- `starting_date: optional string`

  UTC date in YYYY-MM-DD format. Start of a date range (inclusive). Enables rollup mode: one row per entity aggregated over the whole range — addable counters are summed across days, and a distinct count is never summed where summing could double-count (a field's range value is recomputed exactly over the window, approximate with typical error under 2%, null, or — for the creation-event counts, whose per-day values cannot overlap — a per-day sum that is itself exact; each field's own description says which). Use either `date` or `starting_date`, not both. Data is typically available with a 1-day lag (varies by query; the error for a too-recent date names the latest available day) and may be revised by a few percent over the following days. No earlier than 2026-01-01.

  format: date

## Headers

- `"anthropic-version": optional string`

  The version of the Claude API you want to use.

  Read more about versioning and our version history [here](https://platform.claude.com/docs/en/api/versioning?sdk=http).

## Returns

- `data: array of BetaAnalyticsSkillActivity`

  - `attributed_list_price: string or null`

    List-price (rate-card) value of the member requests attributed to this skill, as a decimal string in the minor unit of `currency` (cents for USD), from Claude Code, Cowork, and Office Agent request-level attribution — the value of requests that involved the skill, not the skill's incremental cost. Unlike `estimated_overage_spend` this reflects usage value regardless of how it was funded — seat-covered usage counts — but it is undiscounted and does not tie to billed spend or the organization's spend reporting. claude.ai chat usage carries no request-level attribution and contributes nothing: the field is null on `chat` product rows and on `office_agent` product cuts dated before 2026-06-18 (the Office Agent attribution data-start), and on ungrouped rows it covers the Claude Code + Cowork + Office Agent share only (null when no attributable usage exists). Also null under the same conditions as `estimated_overage_spend` (spend reporting not enabled for this organization, `office_agent` product cuts before the 2026-06-18 data-start). "0" means attributable usage existed but none was attributed to this skill. Addable across days: date-range rollup mode returns the window's sum. On `group_by[]` and `filter[]` shapes both amounts can total below the ungrouped value for the same skill over the same date or range: spend attributed to a member–skill pair with no counted usage on that day is excluded from those cuts.

  - `chat_metrics: BetaAnalyticsSkillChatMetrics`

    Claude.ai activity metrics for a single skill on a given day.

    - `distinct_conversation_skill_used_count: number or null`

      Number of distinct conversations in which the skill was used. A skill counts as used only when it is explicitly activated — the model (or the user, via the skill's slash command) invokes it, reading its instructions into context as part of that activation. Skills that are merely installed or listed as available, or whose content reaches the context without an activation (preloaded, hook-injected, or read as a plain file), are not counted. Approximate (typical error <2%) in date-range mode. Null on aggregated rows where a distinct count cannot be computed.

  - `claude_code_metrics: BetaAnalyticsSkillClaudeCodeMetrics`

    Claude Code activity metrics for a single skill on a given day.

    - `distinct_session_skill_used_count: number or null`

      Number of distinct Claude Code sessions in which the skill was used. A skill counts as used only when it is explicitly activated — the model (or the user, via the skill's slash command) invokes it, reading its instructions into context as part of that activation. Skills that are merely installed or listed as available, or whose content reaches the context without an activation (preloaded, hook-injected, or read as a plain file), are not counted. Approximate (typical error <2%) in date-range mode. Null on aggregated rows where a distinct count cannot be computed.

  - `cowork_metrics: BetaAnalyticsSkillCoworkMetrics`

    Cowork activity metrics for a single skill on a given day.

    - `distinct_session_skill_used_count: number or null`

      Number of distinct Cowork sessions in which the skill was used. A skill counts as used only when it is explicitly activated — the model (or the user, via the skill's slash command) invokes it, reading its instructions into context as part of that activation. Skills that are merely installed or listed as available, or whose content reaches the context without an activation (preloaded, hook-injected, or read as a plain file), are not counted. Approximate (typical error <2%) in date-range mode. Null on aggregated rows where a distinct count cannot be computed.

  - `currency: string or null`

    Currency for this row's monetary fields (`estimated_overage_spend` and `attributed_list_price`), as an uppercase ISO-4217 code. Always "USD" when either amount is populated; null whenever both amounts are null.

  - `distinct_user_count: number`

    Number of distinct users who used the skill on the requested day, or, in date-range mode, over the requested window — recomputed as an exact distinct count over the window, never a sum of per-day values. A skill counts as used only when it is explicitly activated — the model (or the user, via the skill's slash command) invokes it, reading its instructions into context as part of that activation. Skills that are merely installed or listed as available, or whose content reaches the context without an activation (preloaded, hook-injected, or read as a plain file), are not counted.

  - `enable_count: number or null`

    Distinct accounts that enabled this skill on the requested day (claude.ai only — the skill analog of plugin `install_count`). The count is org-wide: null when enable reporting is not enabled for this organization, or when the request scopes to `user_id` / `rbac_group_id` / `product` via `group_by[]` or `filter[]` (an org-wide count would be misleading on per-cut rows). A distinct count, not an event count: summing across days double-counts members who enable the skill on more than one day, so it is also null in date-range rollup mode (`starting_date`/`ending_date`).

  - `estimated_overage_spend: string or null`

    Estimated overage spend attributed to this skill, as a decimal string in the minor unit of `currency` (cents for USD; "1250" is $12.50, fractional cents possible) — an allocation of each member's daily post-discount, pre-credit metered overage spend (the same cost basis as the organization's spend reporting and the Cost & Usage API, so per-skill figures are directly comparable; spend with no skill attribution — including any member-day without skill invocations — is not represented, so skill rows sum to at most those totals) across the skills the member used. Overage only: usage covered by included seat allowances bills nothing and allocates $0 here — see `attributed_list_price` for the funding-independent usage-value companion. Claude Code, Cowork, and Office Agent spend use request-level skill attribution; claude.ai chat spend is approximated proportionally to skill-invoking messages. An estimate, not a billing number — and the cost of the requests/messages that involved the skill, not the skill's incremental cost (the same request would still have cost something without the skill active). "0" means no overage spend was attributed; null when spend reporting is not enabled for this organization, on `office_agent` product cuts dated before 2026-06-18 (the Office Agent attribution data-start). Addable across days: date-range rollup mode (`starting_date`/`ending_date`) returns the window's sum. With `group_by[]=user_id` each row carries the user's own attributed spend. On `group_by[]` and `filter[]` shapes both amounts can total below the ungrouped value for the same skill over the same date or range: spend attributed to a member–skill pair with no counted usage on that day is excluded from those cuts.

  - `invocation_count: number or null`

    Total number of times this skill was invoked on the requested day (the skill analog of plugin `invocation_count`). Unlike `distinct_user_count` — which answers '\# of users' — this is the true '# of uses'. A skill counts as used only when it is explicitly activated — the model (or the user, via the skill's slash command) invokes it, reading its instructions into context as part of that activation. Skills that are merely installed or listed as available, or whose content reaches the context without an activation (preloaded, hook-injected, or read as a plain file), are not counted. Null when invocation reporting is not enabled for this organization. Sum across a date range for total uses in the window — date-range rollup mode (`starting_date`/`ending_date`) returns this sum directly.

  - `office_metrics: BetaAnalyticsSkillOfficeMetrics`

    Office Agent activity metrics for a single skill on a given day, broken out by Office product.

    - `excel: BetaAnalyticsSkillOfficeProductMetrics`

      Office Agent activity metrics for a single skill on a given day within one Office product.

      - `distinct_session_skill_used_count: number or null`

        Number of distinct Office Agent sessions in which the skill was used. A skill counts as used only when it is explicitly activated — the model (or the user, via the skill's slash command) invokes it, reading its instructions into context as part of that activation. Skills that are merely installed or listed as available, or whose content reaches the context without an activation (preloaded, hook-injected, or read as a plain file), are not counted. Approximate (typical error <2%) in date-range mode. Null on aggregated rows where a distinct count cannot be computed.

    - `outlook: BetaAnalyticsSkillOfficeProductMetrics`

      Office Agent activity metrics for a single skill on a given day within one Office product.

    - `powerpoint: BetaAnalyticsSkillOfficeProductMetrics`

      Office Agent activity metrics for a single skill on a given day within one Office product.

    - `word: BetaAnalyticsSkillOfficeProductMetrics`

      Office Agent activity metrics for a single skill on a given day within one Office product.

  - `plugin_id: string or null`

    ID of the plugin that the skill came from, as the Plugins API returns it. Null if that isn't known, and for Anthropic's plugins.

  - `share_status: "organization" or "private" or "public" or null`

    Skill share status (claude.ai only): one of `private`, `organization`, or `public`. Null for skills used only in Claude Code or Office (no per-skill share-status concept) and when share-status reporting is not yet available for the organization. Filterable via `filter[]=share_status:{value}`.

    - `"organization"`

    - `"private"`

    - `"public"`

  - `skill_display_name: string or null`

    Human-readable display name for rows whose `skill_name` is an opaque skill id (user/organization skill types and plugin-delivered skills, whose user-defined names usage reports generally withhold). Organization-shared skills and skills delivered by the organization's own plugins (its plugin marketplaces and its library) resolve; plugin skill names are shown without their 'plugin:' prefix. The literal 'unknown' bucket row gets a fixed 'Unknown skill' label. For a member's own skill (private or personal-plugin) it is null, except when the skill's owner used it from Claude Code or Cowork in the requested period: then it shows the name that client reported at the time. Apart from that, the names of members' own skills are not disclosed to analytics-key holders. Also null for Anthropic-provided plugin skills (not resolved), for an organization skill or plugin whose name can no longer be found (for example, one since deleted), when `skill_name` is already a display name, or when display-name resolution is not enabled for this organization.

  - `skill_name: string`

    Name of the skill

  - `chat_cowork_unified_metrics: optional BetaAnalyticsSkillChatCoworkUnifiedMetrics or null`

    Skill use recorded while members had Chat and Cowork unified (Cowork's features inside claude.ai chat) turned on, split into chat conversations and Cowork sessions. A count is null in date-range mode where it cannot be computed. Omitted from the response where Chat and Cowork unified is not available.

    - `chat: BetaAnalyticsSkillChatCoworkUnifiedChatMetrics`

      A skill's use in chat conversations recorded while members had
      Chat and Cowork unified turned on.

      - `distinct_conversation_skill_used_count: number or null`

        Same measure as `chat_metrics.distinct_conversation_skill_used_count`, for activity recorded while members had Chat and Cowork unified turned on. Approximate (typical error <2%) in date-range mode. Null on aggregated rows where a distinct count cannot be computed.

    - `sessions: BetaAnalyticsSkillChatCoworkUnifiedSessionsMetrics`

      A skill's use in Cowork sessions recorded while members had Chat
      and Cowork unified turned on.

      - `distinct_session_skill_used_count: number or null`

        Same measure as `cowork_metrics.distinct_session_skill_used_count`, for activity recorded while members had Chat and Cowork unified turned on. Approximate (typical error <2%) in date-range mode. Null on aggregated rows where a distinct count cannot be computed.

  - `product: optional string or null`

    Product that produced this row's activity: one of `chat`, `claude_code`, `cowork`, `office_agent`, or `chat_cowork_unified` (Chat and Cowork unified). These are the canonical Cost & Usage product names; an `office_agent` row's per-surface breakdown is in its `office_metrics`. On `/plugins` only `cowork`, `claude_code` and `chat_cowork_unified` occur (the only surfaces with plugin attribution); on `/artifacts` only `chat`, `claude_code`, `cowork` and `chat_cowork_unified` occur (the surfaces that create artifacts); `/apps/chat/projects` does not support the product dimension (a `product` entry in `group_by[]` or `filter[]` there is rejected). Present only when the request grouped by `product`.

  - `rbac_group_id: optional string or null`

    Tagged RBAC group identifier (`rbac_group_...`), matching the spend-limits API spelling. Present only when the request grouped by `rbac_group_id`.

  - `rbac_group_name: optional string or null`

    Resolved RBAC group display name, alongside `rbac_group_id` when name resolution is available. Null if the group has been deleted or its name could not be resolved; `rbac_group_id` remains the stable key.

  - `user_id: optional string or null`

    Tagged user identifier (e.g. `user_...`). Present only when the request grouped by `user_id`.

- `next_page: string or null`

  Opaque cursor for the next page, or null if no more results

## Example

```bash
curl https://api.anthropic.com/v1/organizations/analytics/skills \
    -H 'anthropic-version: 2026-10-21' \
    -H "Authorization: Bearer $ANTHROPIC_API_KEY"
```

### Response (200)

```json
{
  "data": [
    {
      "attributed_list_price": "attributed_list_price",
      "chat_metrics": {
        "distinct_conversation_skill_used_count": 0
      },
      "claude_code_metrics": {
        "distinct_session_skill_used_count": 0
      },
      "cowork_metrics": {
        "distinct_session_skill_used_count": 0
      },
      "currency": "currency",
      "distinct_user_count": 0,
      "enable_count": 0,
      "estimated_overage_spend": "estimated_overage_spend",
      "invocation_count": 0,
      "office_metrics": {
        "excel": {
          "distinct_session_skill_used_count": 0
        },
        "outlook": {
          "distinct_session_skill_used_count": 0
        },
        "powerpoint": {
          "distinct_session_skill_used_count": 0
        },
        "word": {
          "distinct_session_skill_used_count": 0
        }
      },
      "plugin_id": "plugin_id",
      "share_status": "organization",
      "skill_display_name": "skill_display_name",
      "skill_name": "skill_name",
      "chat_cowork_unified_metrics": {
        "chat": {
          "distinct_conversation_skill_used_count": 0
        },
        "sessions": {
          "distinct_session_skill_used_count": 0
        }
      },
      "product": "product",
      "rbac_group_id": "rbac_group_id",
      "rbac_group_name": "rbac_group_name",
      "user_id": "user_id"
    }
  ],
  "next_page": "next_page"
}
```