---
title: Get Skill Version
url: https://platform.claude.com/docs/en/api/beta/skills/versions/retrieve
---

# Get Skill Version

**GET** `/v1/skills/{skill_id}/versions/{version}`

Get Skill Version

## Path parameters

- `skill_id: string`

  Unique identifier for the skill.

  The format and length of IDs may change over time.

- `version: string`

  Identifies the skill version: a version ID, or the literal `latest` for the skill's most recent version.

  Requests carrying the `skills-2025-10-02` beta header address versions by their Unix epoch timestamp instead (e.g., "1759178010641129").

## Headers

- `"anthropic-version": optional string`

  The version of the Claude API you want to use.

  Read more about versioning and our version history [here](https://platform.claude.com/docs/en/api/versioning?sdk=http).

- `"anthropic-beta": optional array of AnthropicBeta`

  Optional header to specify the beta version(s) you want to use.

  - `string`

  - `"computer-use-2024-10-22"`

  - `"computer-use-2025-01-24"`

  - `"output-128k-2025-02-19"`

  - `"mcp-client-2025-04-04"`

  - `"mcp-client-2025-11-20"`

  - `"dev-full-thinking-2025-05-14"`

  - `"interleaved-thinking-2025-05-14"`

  - `"code-execution-2025-05-22"`

  - `"context-1m-2025-08-07"`

  - `"context-management-2025-06-27"`

  - `"model-context-window-exceeded-2025-08-26"`

  - `"fast-mode-2026-02-01"`

  - `"output-300k-2026-03-24"`

  - `"user-profiles-2026-03-24"`

  - `"user-profiles-2026-08-18"`

  - `"user-profiles-2026-09-04"`

  - `"advisor-tool-2026-03-01"`

  - `"managed-agents-2026-04-01"`

  - `"dreaming-2026-04-21"`

  - `"thinking-token-count-2026-05-13"`

  - `"server-side-fallback-2026-06-01"`

  - `"server-side-fallback-2026-07-01"`

  - `"fallback-credit-2026-06-01"`

  - `"fallback-credit-2026-07-01"`

  - `"agent-memory-2026-07-22"`

  - `"mid-conversation-tool-changes-2026-07-01"`

  - `"compact-2026-01-12"`

  - `"computer-use-2025-11-24"`

  - `"mcp-tunnels-2026-06-22"`

  - `"structured-outputs-2025-11-13"`

  - `"task-budgets-2026-03-13"`

  - `"thinking-display-updates-2026-08-18"`

  - `"mid-conversation-output-config-2026-07-01"`

  - `"thinking-binding-controls-2026-08-01"`

  - `"mid-conversation-system-clear-at-2026-08-21"`

  - `"compact-2026-09-04"`

  - `"inline-tools-2026-09-15"`

  - `"mcp-client-2026-09-15"`

  - `"ce-plugins-2026-09-01"`

  - `"spend-limit-reads-2026-09-26"`

  - `"telemetry-destinations-2026-08-11"`

  - `"webhooks-2026-10-07"`

  - `"admin-user-sign-out-2026-10-08"`

  - `"message-threads-2026-08-12"`

  - `"analytics-usage-cost-2026-08-24"`

  - `"experimental-claude-tag-2026-10-21"`

  - `"admin-ip-allowlist-2026-10-22"`

  - `"ce-claude-code-managed-settings-2026-10-06"`

  - `"ce-connectors-2026-09-16"`

  - `"ce-project-tags-2026-10-09"`

  - `"efs-2026-10-01"`

  - `"google-managed-data-controls-2026-09-01"`

  - `"mcp-client-2026-11-21"`

  - `"platform-efs-attestation-2026-11-05"`

  - `"resumption-2026-10-08"`

  - `"thinking-display-titles-2026-12-01"`

  - `"user-profiles-billing-2026-10-01"`

- `"anthropic-workspace-id": optional string`

  Optional header to select the Workspace for this request. The value is a Workspace ID (for example, `wrkspc_011CZkZaBF1tNoB5wlCeusgy`).

  Only needed for credentials that can act on more than one Workspace. A credential that belongs to a specific Workspace may omit it; if sent, it must match that Workspace.

## Returns

- `BetaSkillVersion object`

  - `type: "skill_version"`

    Object type.

    For Skill Versions, this is always `"skill_version"`.

    default: skill_version

  - `id: string`

    Unique identifier for this Skill Version. The id addresses the version in
    paths and pins it in references.

  - `created_at: string`

    ISO 8601 timestamp of when the skill was created.

    format: date-time

  - `description: string`

    Description of the skill version.

    This is extracted from the SKILL.md file in the skill upload.

  - `name: string`

    The Skill's immutable kebab-case slug, set at creation from the first
    upload's SKILL.md frontmatter `name` (or its enclosing directory). Every
    later upload must resolve to the same value. Also the top-level directory
    of the Skill's mounted files and the base name of a downloaded archive.

  - `skill_id: string`

    Unique identifier for the skill.

    The format and length of IDs may change over time.

## Errors

Any method can also return the general [HTTP errors](https://platform.claude.com/docs/en/api/errors?sdk=http).

Each code below is the value of `error.details.error_code` in the response body.

- `claude_code_key_creator_not_member` (HTTP status 400)

  The API key belongs to the Claude Code workspace, and the user who created it is no longer a member of the organization or of that workspace.

- `organization_on_hold` (HTTP status 400)

  Anthropic has disabled the organization for trust and safety reasons. An organization disabled for any other reason, such as billing, does not get this code. `appeal_url`, when present, is where the organization can appeal.

## Example

```bash
curl https://api.anthropic.com/v1/skills/$SKILL_ID/versions/$VERSION \
    -H 'anthropic-version: 2026-10-21' \
    -H "Authorization: Bearer $ANTHROPIC_API_KEY"
```

### Response (200)

```json
{
  "id": "id",
  "created_at": "2024-10-30T23:58:27.427722Z",
  "description": "description",
  "name": "name",
  "skill_id": "skill_01JAbcdefghijklmnopqrstuvw",
  "type": "skill_version"
}
```

## Example (Claude Platform on AWS)

```bash
curl https://aws-external-anthropic.$AWS_REGION.api.aws/v1/skills/$SKILL_ID/versions/$VERSION \
    -H 'anthropic-version: 2026-10-21' \
    --aws-sigv4 "aws:amz:$AWS_REGION:aws-external-anthropic" \
    --user "$AWS_ACCESS_KEY_ID:$AWS_SECRET_ACCESS_KEY" \
    -H "x-amz-security-token: $AWS_SESSION_TOKEN" \
    -H "anthropic-workspace-id: $ANTHROPIC_AWS_WORKSPACE_ID"
```

## Example (Google Cloud, Anthropic managed)

```bash
curl https://claude.googleapis.com/v1/projects/$ANTHROPIC_GOOGLE_CLOUD_PROJECT/locations/global/workspaces/$ANTHROPIC_GOOGLE_CLOUD_WORKSPACE_ID/invoke/v1/skills/$SKILL_ID/versions/$VERSION \
    -H 'anthropic-version: 2026-10-21' \
    -H "Authorization: Bearer $(gcloud auth application-default print-access-token)"
```

## Example (Microsoft Foundry)

```bash
curl https://$ANTHROPIC_FOUNDRY_RESOURCE.services.ai.azure.com/anthropic/v1/skills/$SKILL_ID/versions/$VERSION \
    -H 'anthropic-version: 2026-10-21' \
    -H "api-key: $ANTHROPIC_FOUNDRY_API_KEY"
```