---
title: Get Slack Channel
url: https://platform.claude.com/docs/en/api/beta/organization/claude_tag/slack_channels/retrieve
---

# Get Slack Channel

**GET** `/v1/organizations/claude_tag/slack_channels/{id}`

Get one Slack channel and its settings. By default `settings` holds what the channel itself stores: a setting that is null there is not set on the channel and is inherited. With `include_inherited=true`, `settings` holds what applies in the channel once the settings levels above it are taken into account, and the request fails with 503 rather than resolve against a settings level that could not be read. Either way `sources` names the settings level each value comes from, so a caller tells the channel's own value from an inherited one by its source, not by whether it is null.

## Path parameters

- `id: string`

  The channel's identifier, starting with `slch_`.

## Query parameters

- `include_inherited: optional boolean`

  When `true`, `settings` holds what applies in the channel once the settings levels above it are taken into account, and every member of `sources` names the level a value comes from. When `false` or left out, `settings` holds what the channel itself stores.

## Headers

- `"anthropic-version": optional string`

  The version of the Claude API you want to use.

  Read more about versioning and our version history [here](https://platform.claude.com/docs/en/api/versioning?sdk=http).

- `"anthropic-beta": optional array of AnthropicBeta`

  This endpoint is in beta: requests must send `experimental-claude-tag-2026-10-21` in this header.

  - `string`

  - `"computer-use-2024-10-22"`

  - `"computer-use-2025-01-24"`

  - `"output-128k-2025-02-19"`

  - `"mcp-client-2025-04-04"`

  - `"mcp-client-2025-11-20"`

  - `"dev-full-thinking-2025-05-14"`

  - `"interleaved-thinking-2025-05-14"`

  - `"code-execution-2025-05-22"`

  - `"context-1m-2025-08-07"`

  - `"context-management-2025-06-27"`

  - `"model-context-window-exceeded-2025-08-26"`

  - `"fast-mode-2026-02-01"`

  - `"output-300k-2026-03-24"`

  - `"user-profiles-2026-03-24"`

  - `"user-profiles-2026-08-18"`

  - `"user-profiles-2026-09-04"`

  - `"advisor-tool-2026-03-01"`

  - `"managed-agents-2026-04-01"`

  - `"dreaming-2026-04-21"`

  - `"thinking-token-count-2026-05-13"`

  - `"server-side-fallback-2026-06-01"`

  - `"server-side-fallback-2026-07-01"`

  - `"fallback-credit-2026-06-01"`

  - `"fallback-credit-2026-07-01"`

  - `"agent-memory-2026-07-22"`

  - `"mid-conversation-tool-changes-2026-07-01"`

  - `"compact-2026-01-12"`

  - `"computer-use-2025-11-24"`

  - `"mcp-tunnels-2026-06-22"`

  - `"structured-outputs-2025-11-13"`

  - `"task-budgets-2026-03-13"`

  - `"thinking-display-updates-2026-08-18"`

  - `"mid-conversation-output-config-2026-07-01"`

  - `"thinking-binding-controls-2026-08-01"`

  - `"mid-conversation-system-clear-at-2026-08-21"`

  - `"compact-2026-09-04"`

  - `"inline-tools-2026-09-15"`

  - `"mcp-client-2026-09-15"`

  - `"ce-plugins-2026-09-01"`

  - `"spend-limit-reads-2026-09-26"`

  - `"telemetry-destinations-2026-08-11"`

  - `"webhooks-2026-10-07"`

  - `"admin-user-sign-out-2026-10-08"`

  - `"message-threads-2026-08-12"`

  - `"analytics-usage-cost-2026-08-24"`

  - `"experimental-claude-tag-2026-10-21"`

  - `"admin-ip-allowlist-2026-10-22"`

  - `"ce-claude-code-managed-settings-2026-10-06"`

  - `"ce-connectors-2026-09-16"`

  - `"ce-project-tags-2026-10-09"`

  - `"efs-2026-10-01"`

  - `"google-managed-data-controls-2026-09-01"`

  - `"mcp-client-2026-11-21"`

  - `"platform-efs-attestation-2026-11-05"`

  - `"resumption-2026-10-08"`

  - `"thinking-display-titles-2026-12-01"`

  - `"user-profiles-billing-2026-10-01"`

## Returns

- `BetaClaudeTagSlackChannel object`

  A Slack channel set up for Claude Tag, with the settings it stores or, with `include_inherited`, the settings that apply in it.

  - `type: "slack_channel"`

  - `id: string`

    The channel's identifier. Starts with `slch_`. It does not change for as long as the channel is set up, with one exception: a channel that is not configured can get a new one. A channel that is removed and set up again also has a new one. The old one keeps returning 404; look the channel up by its Slack identifiers for the new one.

  - `created_at: string`

    Time the channel was set up, by whichever route. It does not change for as long as `id` does not.

    format: date-time

  - `settings: BetaClaudeTagSettings`

    What the channel itself stores or, with `include_inherited`, what applies in it. `sources` says which.

    - `enabled: boolean or null`

      Whether Claude is on. The nearest settings level that sets it decides.

    - `environment_id: string or null`

      The environment Claude's sessions run in, starting with `env_`, or the identifier of a self-hosted runner pool, starting with `ccpool_`. The nearest settings level that sets it decides.

    - `guest_policy: BetaClaudeTagGuestPolicy or null`

      What Claude does in a channel while a Slack guest is in it. The nearest settings level that sets it decides.

      - `BetaClaudeTagGuestPolicyAllow object`

        Claude answers in the channel.

        - `type: "allow"`

      - `BetaClaudeTagGuestPolicyRestrict object`

        Claude does not answer in the channel.

        - `type: "restrict"`

      - `BetaClaudeTagGuestPolicyChannelOnly object`

        Claude answers with only the Bundles attached to the channel itself.

        - `type: "channel_only"`

    - `instructions: string or null`

      Instructions for Claude. Instructions add up: the text of every settings level that sets it is joined, broadest first.

    - `model: string or null`

      The model Claude uses: a model identifier or the name of a model line. The nearest settings level that sets it decides. When none does, Claude uses the product's default model.

    - `reply_mode: BetaClaudeTagReplyMode or null`

      How Claude takes part in the channel. Only a channel stores one, and no settings level passes one on, so it is always null on a workspace. Null on a channel means the channel stores none yet: Claude then follows the reply mode chosen in Slack, if one was, else `automatic`. A stored reply mode can be changed but never cleared.

      - `BetaClaudeTagReplyModeAutomatic object`

        Claude reads along and joins in when it can help, and pauses on its own in quiet or busy channels.

        - `type: "automatic"`

      - `BetaClaudeTagReplyModeMentionOnly object`

        Claude replies only when it is @-mentioned.

        - `type: "mention_only"`

      - `BetaClaudeTagReplyModeAlwaysAwake object`

        Like `automatic`, but Claude never pauses on its own. Available where it is enabled for the channel.

        - `type: "always_awake"`

      - `BetaClaudeTagReplyModeThread object`

        Every new top-level message in the channel gets its own reply from Claude, in a thread under it. Available where it is enabled for the channel, and only once Claude has been used in the channel.

        - `type: "thread"`

  - `slack: BetaClaudeTagSlackChannelIdentifiers`

    Slack's own identifiers for the channel.

    - `channel_id: string`

      Slack's identifier for the channel, starting with `C` or `G`, such as `C0456EFGH`.

      minLength: 2, maxLength: 32

    - `workspace_id: string`

      Slack's identifier for the workspace the channel is in, starting with `T`, such as `T0123ABCD`.

      minLength: 2, maxLength: 32

  - `sources: BetaClaudeTagSettingSources`

    For each setting, the settings level its value in `settings` comes from.

    - `enabled: BetaClaudeTagSettingSource or null`

      The settings level `enabled` comes from.

      - `BetaClaudeTagSlackChannelSettingSource object`

        The value comes from the addressed Slack channel itself.

        - `type: "slack_channel"`

        - `slack_channel_id: string`

          The channel's identifier, starting with `slch_`.

      - `BetaClaudeTagSlackWorkspaceSettingSource object`

        The value comes from a Slack workspace of the organization.

        - `type: "slack_workspace"`

        - `slack_workspace_id: string`

          The workspace's identifier, starting with `slws_`.

      - `BetaClaudeTagSlackParentChannelSettingSource object`

        The value comes from the channel that a code channel was started from. A parent channel contributes `instructions` and `environment_id` only.

        - `type: "slack_parent_channel"`

        - `slack_channel_id: string`

          The parent channel's identifier, starting with `slch_`.

      - `BetaClaudeTagSlackDefaultSettingSource object`

        The value comes from the organization's Slack defaults, which have no identifier.

        - `type: "slack_default"`

      - `BetaClaudeTagDefaultSettingSource object`

        No settings level sets a value, and the built-in default applies.

        - `type: "default"`

      - `BetaClaudeTagSlackGridChannelSettingSource object`

        The value comes from the addressed channel as it is set up under another workspace of its Enterprise Grid: a channel shared across the Grid keeps one Slack channel identifier in every workspace that sees it.

        - `type: "slack_grid_channel"`

        - `slack: BetaClaudeTagSlackChannelIdentifiers`

          Slack's own identifiers for the channel under that other workspace.

    - `environment_id: BetaClaudeTagSettingSource or null`

      The settings level `environment_id` comes from.

    - `guest_policy: BetaClaudeTagSettingSource or null`

      The settings level `guest_policy` comes from.

    - `instructions: array of BetaClaudeTagSettingSource`

      Every settings level that contributes text to `instructions`, broadest first, in the order their text is joined. Empty when none does.

      - `BetaClaudeTagSlackChannelSettingSource object`

        The value comes from the addressed Slack channel itself.

      - `BetaClaudeTagSlackWorkspaceSettingSource object`

        The value comes from a Slack workspace of the organization.

      - `BetaClaudeTagSlackParentChannelSettingSource object`

        The value comes from the channel that a code channel was started from. A parent channel contributes `instructions` and `environment_id` only.

      - `BetaClaudeTagSlackDefaultSettingSource object`

        The value comes from the organization's Slack defaults, which have no identifier.

      - `BetaClaudeTagDefaultSettingSource object`

        No settings level sets a value, and the built-in default applies.

      - `BetaClaudeTagSlackGridChannelSettingSource object`

        The value comes from the addressed channel as it is set up under another workspace of its Enterprise Grid: a channel shared across the Grid keeps one Slack channel identifier in every workspace that sees it.

    - `model: BetaClaudeTagSettingSource or null`

      The settings level `model` comes from.

    - `reply_mode: BetaClaudeTagSettingSource or null`

      The settings level `reply_mode` comes from: the channel when it stores one. With `include_inherited=true` and no stored mode it is `default`.

  - `updated_at: string`

    Time Claude Tag's record of the channel last changed. It moves on every change to a setting, and can also move when something no response holds changes, so a later value says to read the channel again, not that a setting changed. Attaching or detaching a Bundle does not by itself move it.

    format: date-time

## Errors

Any method can also return the general [HTTP errors](https://platform.claude.com/docs/en/api/errors?sdk=http).

Each code below is the value of `error.details.error_code` in the response body.

- `api_key_scope_missing` (HTTP status 403)

  The API key lacks the scope the request needs: `read:claude_tag` for a read, `write:claude_tag` for a change.

- `claude_tag_writes_not_enabled` (HTTP status 403)

  Changes through the Claude Tag API are not enabled for the organization.

- `compliance_configuration_restricted` (HTTP status 403)

  The organization's compliance configuration does not let Claude Tag store anything new.

- `organization_level_scoped_api_key_required` (HTTP status 403)

  The credential is not a scoped API key that is bound at the organization level.

## Example

```bash
curl https://api.anthropic.com/v1/organizations/claude_tag/slack_channels/$ID \
    -H 'anthropic-version: 2026-10-21' \
    -H 'anthropic-beta: experimental-claude-tag-2026-10-21' \
    -H "Authorization: Bearer $ANTHROPIC_API_KEY"
```

### Response (200)

```json
{
  "id": "id",
  "created_at": "2019-12-27T18:11:19.117Z",
  "settings": {
    "enabled": true,
    "environment_id": "environment_id",
    "guest_policy": {
      "type": "allow"
    },
    "instructions": "instructions",
    "model": "model",
    "reply_mode": {
      "type": "automatic"
    }
  },
  "slack": {
    "channel_id": "C0456EFGH",
    "workspace_id": "T0123ABCD"
  },
  "sources": {
    "enabled": {
      "slack_channel_id": "slack_channel_id",
      "type": "slack_channel"
    },
    "environment_id": {
      "slack_channel_id": "slack_channel_id",
      "type": "slack_channel"
    },
    "guest_policy": {
      "slack_channel_id": "slack_channel_id",
      "type": "slack_channel"
    },
    "instructions": [
      {
        "slack_channel_id": "slack_channel_id",
        "type": "slack_channel"
      }
    ],
    "model": {
      "slack_channel_id": "slack_channel_id",
      "type": "slack_channel"
    },
    "reply_mode": {
      "slack_channel_id": "slack_channel_id",
      "type": "slack_channel"
    }
  },
  "type": "slack_channel",
  "updated_at": "2019-12-27T18:11:19.117Z"
}
```