---
title: Get Slack Workspace
url: https://platform.claude.com/docs/en/api/beta/organization/claude_tag/slack_workspaces/retrieve
---

# Get Slack Workspace

**GET** `/v1/organizations/claude_tag/slack_workspaces/{id}`

Get one Slack workspace and its settings. By default `settings` holds what the workspace itself stores: a setting that is null there is not set on the workspace and is inherited. With `include_inherited=true`, `settings` holds what applies in the workspace once the organization's Slack defaults are taken into account, and the request fails with 503 rather than resolve against a settings level that could not be read. Either way `sources` names the settings level each value comes from.

## Path parameters

- `id: string`

  The workspace's identifier, starting with `slws_`.

## Query parameters

- `include_inherited: optional boolean`

  When `true`, `settings` holds what applies in the workspace once the organization's Slack defaults are taken into account, and every member of `sources` names the level a value comes from. When `false` or left out, `settings` holds what the workspace itself stores.

## Headers

- `"anthropic-version": optional string`

  The version of the Claude API you want to use.

  Read more about versioning and our version history [here](https://platform.claude.com/docs/en/api/versioning?sdk=http).

- `"anthropic-beta": optional array of AnthropicBeta`

  This endpoint is in beta: requests must send `experimental-claude-tag-2026-10-21` in this header.

  - `string`

  - `"computer-use-2024-10-22"`

  - `"computer-use-2025-01-24"`

  - `"output-128k-2025-02-19"`

  - `"mcp-client-2025-04-04"`

  - `"mcp-client-2025-11-20"`

  - `"dev-full-thinking-2025-05-14"`

  - `"interleaved-thinking-2025-05-14"`

  - `"code-execution-2025-05-22"`

  - `"context-1m-2025-08-07"`

  - `"context-management-2025-06-27"`

  - `"model-context-window-exceeded-2025-08-26"`

  - `"fast-mode-2026-02-01"`

  - `"output-300k-2026-03-24"`

  - `"user-profiles-2026-03-24"`

  - `"user-profiles-2026-08-18"`

  - `"user-profiles-2026-09-04"`

  - `"advisor-tool-2026-03-01"`

  - `"managed-agents-2026-04-01"`

  - `"dreaming-2026-04-21"`

  - `"thinking-token-count-2026-05-13"`

  - `"server-side-fallback-2026-06-01"`

  - `"server-side-fallback-2026-07-01"`

  - `"fallback-credit-2026-06-01"`

  - `"fallback-credit-2026-07-01"`

  - `"agent-memory-2026-07-22"`

  - `"mid-conversation-tool-changes-2026-07-01"`

  - `"compact-2026-01-12"`

  - `"computer-use-2025-11-24"`

  - `"mcp-tunnels-2026-06-22"`

  - `"structured-outputs-2025-11-13"`

  - `"task-budgets-2026-03-13"`

  - `"thinking-display-updates-2026-08-18"`

  - `"mid-conversation-output-config-2026-07-01"`

  - `"thinking-binding-controls-2026-08-01"`

  - `"mid-conversation-system-clear-at-2026-08-21"`

  - `"compact-2026-09-04"`

  - `"inline-tools-2026-09-15"`

  - `"mcp-client-2026-09-15"`

  - `"ce-plugins-2026-09-01"`

  - `"spend-limit-reads-2026-09-26"`

  - `"telemetry-destinations-2026-08-11"`

  - `"webhooks-2026-10-07"`

  - `"admin-user-sign-out-2026-10-08"`

  - `"message-threads-2026-08-12"`

  - `"analytics-usage-cost-2026-08-24"`

  - `"experimental-claude-tag-2026-10-21"`

  - `"admin-ip-allowlist-2026-10-22"`

  - `"ce-claude-code-managed-settings-2026-10-06"`

  - `"ce-connectors-2026-09-16"`

  - `"ce-project-tags-2026-10-09"`

  - `"efs-2026-10-01"`

  - `"google-managed-data-controls-2026-09-01"`

  - `"mcp-client-2026-11-21"`

  - `"platform-efs-attestation-2026-11-05"`

  - `"resumption-2026-10-08"`

  - `"thinking-display-titles-2026-12-01"`

  - `"user-profiles-billing-2026-10-01"`

## Returns

- `BetaClaudeTagSlackWorkspace object`

  A Slack workspace the organization has connected, itself or through its Slack Enterprise Grid, with the settings it stores or, with `include_inherited`, the settings that apply in it.

  - `type: "slack_workspace"`

  - `id: string`

    The workspace's identifier. Starts with `slws_`. It does not change for as long as the workspace is set up. A workspace that is removed and set up again has a new one, and the old one keeps returning 404; look the workspace up by its Slack identifier for the new one.

  - `created_at: string`

    Time the workspace was set up, by whichever route. It does not change for as long as `id` does not.

    format: date-time

  - `settings: BetaClaudeTagSettings`

    What the workspace itself stores or, with `include_inherited`, what applies in it. `sources` says which.

    - `enabled: boolean or null`

      Whether Claude is on. The nearest settings level that sets it decides.

    - `environment_id: string or null`

      The environment Claude's sessions run in, starting with `env_`, or the identifier of a self-hosted runner pool, starting with `ccpool_`. The nearest settings level that sets it decides.

    - `guest_policy: BetaClaudeTagGuestPolicy or null`

      What Claude does in a channel while a Slack guest is in it. The nearest settings level that sets it decides.

      - `BetaClaudeTagGuestPolicyAllow object`

        Claude answers in the channel.

        - `type: "allow"`

      - `BetaClaudeTagGuestPolicyRestrict object`

        Claude does not answer in the channel.

        - `type: "restrict"`

      - `BetaClaudeTagGuestPolicyChannelOnly object`

        Claude answers with only the Bundles attached to the channel itself.

        - `type: "channel_only"`

    - `instructions: string or null`

      Instructions for Claude. Instructions add up: the text of every settings level that sets it is joined, broadest first.

    - `model: string or null`

      The model Claude uses: a model identifier or the name of a model line. The nearest settings level that sets it decides. When none does, Claude uses the product's default model.

    - `reply_mode: BetaClaudeTagReplyMode or null`

      How Claude takes part in the channel. Only a channel stores one, and no settings level passes one on, so it is always null on a workspace. Null on a channel means the channel stores none yet: Claude then follows the reply mode chosen in Slack, if one was, else `automatic`. A stored reply mode can be changed but never cleared.

      - `BetaClaudeTagReplyModeAutomatic object`

        Claude reads along and joins in when it can help, and pauses on its own in quiet or busy channels.

        - `type: "automatic"`

      - `BetaClaudeTagReplyModeMentionOnly object`

        Claude replies only when it is @-mentioned.

        - `type: "mention_only"`

      - `BetaClaudeTagReplyModeAlwaysAwake object`

        Like `automatic`, but Claude never pauses on its own. Available where it is enabled for the channel.

        - `type: "always_awake"`

      - `BetaClaudeTagReplyModeThread object`

        Every new top-level message in the channel gets its own reply from Claude, in a thread under it. Available where it is enabled for the channel, and only once Claude has been used in the channel.

        - `type: "thread"`

  - `slack: BetaClaudeTagSlackWorkspaceIdentifiers`

    Slack's own identifier for the workspace.

    - `workspace_id: string`

      Slack's identifier for the workspace, starting with `T`, such as `T0123ABCD`.

  - `sources: BetaClaudeTagSettingSources`

    For each setting, the settings level its value in `settings` comes from.

    - `enabled: BetaClaudeTagSettingSource or null`

      The settings level `enabled` comes from.

      - `BetaClaudeTagSlackChannelSettingSource object`

        The value comes from the addressed Slack channel itself.

        - `type: "slack_channel"`

        - `slack_channel_id: string`

          The channel's identifier, starting with `slch_`.

      - `BetaClaudeTagSlackWorkspaceSettingSource object`

        The value comes from a Slack workspace of the organization.

        - `type: "slack_workspace"`

        - `slack_workspace_id: string`

          The workspace's identifier, starting with `slws_`.

      - `BetaClaudeTagSlackParentChannelSettingSource object`

        The value comes from the channel that a code channel was started from. A parent channel contributes `instructions` and `environment_id` only.

        - `type: "slack_parent_channel"`

        - `slack_channel_id: string`

          The parent channel's identifier, starting with `slch_`.

      - `BetaClaudeTagSlackDefaultSettingSource object`

        The value comes from the organization's Slack defaults, which have no identifier.

        - `type: "slack_default"`

      - `BetaClaudeTagDefaultSettingSource object`

        No settings level sets a value, and the built-in default applies.

        - `type: "default"`

      - `BetaClaudeTagSlackGridChannelSettingSource object`

        The value comes from the addressed channel as it is set up under another workspace of its Enterprise Grid: a channel shared across the Grid keeps one Slack channel identifier in every workspace that sees it.

        - `type: "slack_grid_channel"`

        - `slack: BetaClaudeTagSlackChannelIdentifiers`

          Slack's own identifiers for the channel under that other workspace.

          - `channel_id: string`

            Slack's identifier for the channel, starting with `C` or `G`, such as `C0456EFGH`.

            minLength: 2, maxLength: 32

          - `workspace_id: string`

            Slack's identifier for the workspace the channel is in, starting with `T`, such as `T0123ABCD`.

            minLength: 2, maxLength: 32

    - `environment_id: BetaClaudeTagSettingSource or null`

      The settings level `environment_id` comes from.

    - `guest_policy: BetaClaudeTagSettingSource or null`

      The settings level `guest_policy` comes from.

    - `instructions: array of BetaClaudeTagSettingSource`

      Every settings level that contributes text to `instructions`, broadest first, in the order their text is joined. Empty when none does.

      - `BetaClaudeTagSlackChannelSettingSource object`

        The value comes from the addressed Slack channel itself.

      - `BetaClaudeTagSlackWorkspaceSettingSource object`

        The value comes from a Slack workspace of the organization.

      - `BetaClaudeTagSlackParentChannelSettingSource object`

        The value comes from the channel that a code channel was started from. A parent channel contributes `instructions` and `environment_id` only.

      - `BetaClaudeTagSlackDefaultSettingSource object`

        The value comes from the organization's Slack defaults, which have no identifier.

      - `BetaClaudeTagDefaultSettingSource object`

        No settings level sets a value, and the built-in default applies.

      - `BetaClaudeTagSlackGridChannelSettingSource object`

        The value comes from the addressed channel as it is set up under another workspace of its Enterprise Grid: a channel shared across the Grid keeps one Slack channel identifier in every workspace that sees it.

    - `model: BetaClaudeTagSettingSource or null`

      The settings level `model` comes from.

    - `reply_mode: BetaClaudeTagSettingSource or null`

      The settings level `reply_mode` comes from: the channel when it stores one. With `include_inherited=true` and no stored mode it is `default`.

  - `updated_at: string`

    Time Claude Tag's record of the workspace last changed. It moves on every change to a setting, and can also move when something no response holds changes, so a later value says to read the workspace again, not that a setting changed. Attaching or detaching a Bundle does not by itself move it.

    format: date-time

## Errors

Any method can also return the general [HTTP errors](https://platform.claude.com/docs/en/api/errors?sdk=http).

Each code below is the value of `error.details.error_code` in the response body.

- `api_key_scope_missing` (HTTP status 403)

  The API key lacks the scope the request needs: `read:claude_tag` for a read, `write:claude_tag` for a change.

- `claude_tag_writes_not_enabled` (HTTP status 403)

  Changes through the Claude Tag API are not enabled for the organization.

- `compliance_configuration_restricted` (HTTP status 403)

  The organization's compliance configuration does not let Claude Tag store anything new.

- `organization_level_scoped_api_key_required` (HTTP status 403)

  The credential is not a scoped API key that is bound at the organization level.

## Example

```bash
curl https://api.anthropic.com/v1/organizations/claude_tag/slack_workspaces/$ID \
    -H 'anthropic-version: 2026-10-21' \
    -H 'anthropic-beta: experimental-claude-tag-2026-10-21' \
    -H "Authorization: Bearer $ANTHROPIC_API_KEY"
```

### Response (200)

```json
{
  "id": "id",
  "created_at": "2019-12-27T18:11:19.117Z",
  "settings": {
    "enabled": true,
    "environment_id": "environment_id",
    "guest_policy": {
      "type": "allow"
    },
    "instructions": "instructions",
    "model": "model",
    "reply_mode": {
      "type": "automatic"
    }
  },
  "slack": {
    "workspace_id": "workspace_id"
  },
  "sources": {
    "enabled": {
      "slack_channel_id": "slack_channel_id",
      "type": "slack_channel"
    },
    "environment_id": {
      "slack_channel_id": "slack_channel_id",
      "type": "slack_channel"
    },
    "guest_policy": {
      "slack_channel_id": "slack_channel_id",
      "type": "slack_channel"
    },
    "instructions": [
      {
        "slack_channel_id": "slack_channel_id",
        "type": "slack_channel"
      }
    ],
    "model": {
      "slack_channel_id": "slack_channel_id",
      "type": "slack_channel"
    },
    "reply_mode": {
      "slack_channel_id": "slack_channel_id",
      "type": "slack_channel"
    }
  },
  "type": "slack_workspace",
  "updated_at": "2019-12-27T18:11:19.117Z"
}
```