---
title: Get Spend Limit
url: https://platform.claude.com/docs/en/api/beta/organization/spend_limits/retrieve
---

# Get Spend Limit

**GET** `/v1/organizations/spend_limits/{spend_limit_id}`

Retrieve a spend limit by ID.

## Path parameters

- `spend_limit_id: string`

  ID of the Spend Limit.

## Headers

- `"anthropic-version": optional string`

  The version of the Claude API you want to use.

  Read more about versioning and our version history [here](https://platform.claude.com/docs/en/api/versioning?sdk=http).

## Returns

- `BetaSpendLimit object`

  A configured spend limit: a cap on metered spend for one scope and period.

  - `type: "spend_limit"`

    Object type. Always `spend_limit`.

    default: spend_limit

  - `id: string`

    Unique tagged ID of the spend limit (`spl_...`).

  - `amount: string or null`

    Limit amount as a non-negative integer decimal string in the minor unit of `currency` (cents for USD): "50000" is $500.00. `null` means no numeric cap is configured at this scope — see the effective report for whether a limit applies.

  - `auto_raise: BetaSpendLimitAutoRaise or null`

    Read-only. The automatic raise on this limit, or `null` if it has none. Only a Claude Enterprise member's per-user limit can have one. The raise is set when the member's spend-limit increase request is approved automatically, and Anthropic reverts the limit some time after the raise's `expires_at`. Setting the limit to a different amount before the revert, through this API or in claude.ai, ends the raise for good: this field becomes `null` and the limit is not reverted, even if a later write sets the raised amount again. Setting the same amount leaves the raise in place, and the limit still reverts. A later period's automatic approval can start a new raise on the same limit.

    - `expires_at: string`

      RFC 3339 datetime at which the raise expires: the start of the limit's next period. The limit keeps the raised amount until Anthropic reverts it some time later, so this can be in the past.

      format: date-time

    - `reverts_to: BetaSpendLimitAutoRaiseRevertsTo`

      What the revert does: restore the member's earlier per-user amount, or remove this limit so an inherited one applies again.

      - `BetaSpendLimitAutoRaiseRevertsToAmount object`

        The member had a per-user limit before the raise. The revert restores
        this amount.

        - `type: "amount"`

          Always `amount` for this variant.

          default: amount

        - `amount: string`

          The per-user limit the member had before the raise, as a non-negative integer decimal string in the minor unit of the limit's `currency`.

      - `BetaSpendLimitAutoRaiseRevertsToInherited object`

        The member had no per-user limit for this period before the raise. The
        revert removes this limit, and any inherited limit applies again.

        - `type: "inherited"`

          Always `inherited` for this variant.

          default: inherited

    - `spend_limit_increase_request_id: string`

      Tagged ID (`slir_...`) of the spend-limit increase request whose automatic approval set this limit.

  - `created_at: string`

    RFC 3339 datetime at which the spend limit was created.

    format: date-time

  - `currency: string`

    ISO 4217 code of the organization's billing currency; the unit for `amount`.

  - `is_enabled: boolean`

    Read-only. `false` when extra usage is switched off for this organization (`organization` limit); `amount` is kept and applies again when it's switched back on. Always `true` for other limits.

  - `period: BetaSpendLimitPeriod`

    Length of the window the limit resets over. `amount` caps spend within each period.

    - `"daily"`

    - `"monthly"`

    - `"weekly"`

  - `scope: BetaSpendLimitUserScope or BetaSpendLimitSeatTierScope or BetaSpendLimitRBACGroupScope or 4 more`

    What the limit applies to. A tagged union on `type`; each variant carries the identifier for its scope.

    - `BetaSpendLimitUserScope object`

      Scope selecting a single member of the organization.

      - `type: "user"`

        Scope type. Always `user` for this scope.

        default: user

      - `user_id: string`

        Tagged ID of the member the spend limit applies to.

    - `BetaSpendLimitSeatTierScope object`

      - `type: "seat_tier"`

        default: seat_tier

      - `seat_tier: string`

    - `BetaSpendLimitRBACGroupScope object`

      - `type: "rbac_group"`

        default: rbac_group

      - `rbac_group_id: string`

    - `BetaSpendLimitOrganizationServiceScope object`

      - `type: "organization_service"`

        default: organization_service

      - `service: string`

    - `BetaSpendLimitOrganizationScope object`

      - `type: "organization"`

        default: organization

    - `BetaSpendLimitWorkspaceScope object`

      Scope selecting one workspace of a Claude Console organization.

      - `type: "workspace"`

        Scope type. Always `workspace` for this scope.

        default: workspace

      - `workspace_id: string`

        Tagged ID of the workspace the spend limit applies to.

    - `BetaSpendLimitUsageTierScope object`

      Scope of the monthly spend cap Anthropic sets for a Claude Console
      organization from its usage tier, or a higher cap Anthropic granted the
      organization. Read-only; its `created_at` and `updated_at` are the
      organization's creation time, so `amount` can change while `updated_at` stays
      the same.

      - `type: "usage_tier"`

        Scope type. Always `usage_tier` for this scope.

        default: usage_tier

  - `updated_at: string`

    RFC 3339 datetime at which the spend limit was last modified.

    format: date-time

## Errors

Any method can also return the general [HTTP errors](https://platform.claude.com/docs/en/api/errors?sdk=http).

Each code below is the value of `error.details.error_code` in the response body.

- `spend_limits_admin_api_writes_not_enabled` (HTTP status 403)

  The organization cannot retrieve, set or delete spend limits with an Admin API credential.

## Example

```bash
curl https://api.anthropic.com/v1/organizations/spend_limits/$SPEND_LIMIT_ID \
    -H 'anthropic-version: 2026-10-21' \
    -H "Authorization: Bearer $ANTHROPIC_API_KEY"
```

### Response (200)

```json
{
  "id": "id",
  "amount": "50000",
  "auto_raise": {
    "expires_at": "2019-12-27T18:11:19.117Z",
    "reverts_to": {
      "amount": "50000",
      "type": "amount"
    },
    "spend_limit_increase_request_id": "spend_limit_increase_request_id"
  },
  "created_at": "2019-12-27T18:11:19.117Z",
  "currency": "USD",
  "is_enabled": true,
  "period": "daily",
  "scope": {
    "type": "user",
    "user_id": "user_01WxYzAbCdEfGhJkMnPqRsTu"
  },
  "type": "spend_limit",
  "updated_at": "2019-12-27T18:11:19.117Z"
}
```