---
title: Get Spend Limit Increase Request
url: https://platform.claude.com/docs/en/api/beta/organization/spend_limits/increase_requests/retrieve
---

# Get Spend Limit Increase Request

**GET** `/v1/organizations/spend_limit_increase_requests/{spend_limit_increase_request_id}`

Retrieve a spend limit increase request.

While `pending`, the response includes a live `spend_summary` for the
requester at the request's period.

## Path parameters

- `spend_limit_increase_request_id: string`

  ID of the spend limit increase request.

## Headers

- `"anthropic-version": optional string`

  The version of the Claude API you want to use.

  Read more about versioning and our version history [here](https://platform.claude.com/docs/en/api/versioning?sdk=http).

## Returns

- `BetaSpendLimitIncreaseRequest object`

  - `type: "spend_limit_increase_request"`

    default: spend_limit_increase_request

  - `id: string`

  - `actor: BetaSpendLimitIncreaseRequestActor`

    Who submitted the increase request.

    - `BetaSpendLimitUserActor object`

      A user within the organization. `name` and `email_address` are
      null when the underlying account is unavailable or has been deleted;
      `deleted` is true only for deleted accounts.

      - `type: "user_actor"`

        Actor type. Always `user_actor`.

        default: user_actor

      - `deleted: boolean`

        True only when the underlying account has been deleted.

        default: false

      - `email_address: string or null`

        The user's email address. Null when the account is unavailable or has been deleted.

      - `name: string or null`

        The user's current display name. Null when the account is unavailable, has been deleted, or has no name set.

      - `user_id: string`

        Tagged ID of the user.

    - `BetaSpendLimitScopedAPIKeyActor object`

      A scoped Admin API key acting on behalf of the organization.

      - `type: "scoped_api_key_actor"`

        default: scoped_api_key_actor

      - `scoped_api_key_id: string`

  - `created_at: string`

    format: date-time

  - `period: BetaSpendLimitPeriod`

    - `"daily"`

    - `"monthly"`

    - `"weekly"`

  - `resolution: BetaSpendLimitIncreaseRequestResolution or null`

    How the request was resolved, or `null` while it is pending.

    - `BetaSpendLimitIncreaseRequestDecisionResolution object`

      The request was resolved in some way other than automatic approval: an
      approve or deny call to this API, an admin's action in claude.ai, or an
      action by Anthropic.

      - `type: "decision"`

        Always `decision` for this variant.

        default: decision

    - `BetaSpendLimitIncreaseRequestAutoApprovalResolution object`

      The request was approved automatically under the organization's
      auto-approval setting. The member's per-user limit for the request's
      `period` was raised by a fixed amount for the rest of that period. While
      the raise is in place, that limit's `auto_raise` field says when it
      expires.

      - `type: "auto_approval"`

        Always `auto_approval` for this variant.

        default: auto_approval

      - `amount: string`

        The per-user limit the approval set, as a non-negative integer decimal string in the minor unit of `currency`.

      - `currency: string`

        ISO 4217 code of the currency of `amount` and `increase_amount`.

      - `increase_amount: string`

        What the approval added to the limit that stopped the member, as a non-negative integer decimal string in the minor unit of `currency`.

  - `resolved_at: string or null`

    format: date-time

  - `resolved_by: BetaSpendLimitIncreaseRequestResolvedBy or null`

    Who approved or denied the increase request.

    - `BetaSpendLimitUserActor object`

      A user within the organization. `name` and `email_address` are
      null when the underlying account is unavailable or has been deleted;
      `deleted` is true only for deleted accounts.

    - `BetaSpendLimitScopedAPIKeyActor object`

      A scoped Admin API key acting on behalf of the organization.

  - `spend_summary: BetaSpendSummary or null`

    Per-member effective-limit report row (`GET /spend_limits/effective`).

    - `actor: BetaSpendLimitUserActor or BetaSpendLimitScopedAPIKeyActor`

      - `BetaSpendLimitUserActor object`

        A user within the organization. `name` and `email_address` are
        null when the underlying account is unavailable or has been deleted;
        `deleted` is true only for deleted accounts.

      - `BetaSpendLimitScopedAPIKeyActor object`

        A scoped Admin API key acting on behalf of the organization.

    - `amount: string or null`

      Effective limit amount as a non-negative integer decimal string in the minor unit of `currency` (cents for USD). `null` means no limit applies for this row's `period` — each period resolves independently, so another period may still cap this member.

    - `auto_raise: BetaSpendLimitAutoRaise or null`

      The `auto_raise` of the limit that `spend_limit_id` identifies: `null` unless `source` is the member's own per-user limit (type `user`) and that limit has an automatic raise.

      - `expires_at: string`

        RFC 3339 datetime at which the raise expires: the start of the limit's next period. The limit keeps the raised amount until Anthropic reverts it some time later, so this can be in the past.

        format: date-time

      - `reverts_to: BetaSpendLimitAutoRaiseRevertsTo`

        What the revert does: restore the member's earlier per-user amount, or remove this limit so an inherited one applies again.

        - `BetaSpendLimitAutoRaiseRevertsToAmount object`

          The member had a per-user limit before the raise. The revert restores
          this amount.

          - `type: "amount"`

            Always `amount` for this variant.

            default: amount

          - `amount: string`

            The per-user limit the member had before the raise, as a non-negative integer decimal string in the minor unit of the limit's `currency`.

        - `BetaSpendLimitAutoRaiseRevertsToInherited object`

          The member had no per-user limit for this period before the raise. The
          revert removes this limit, and any inherited limit applies again.

          - `type: "inherited"`

            Always `inherited` for this variant.

            default: inherited

      - `spend_limit_increase_request_id: string`

        Tagged ID (`slir_...`) of the spend-limit increase request whose automatic approval set this limit.

    - `currency: string`

      ISO 4217 code of the organization's billing currency; the unit for `amount` and `period_to_date_spend`.

    - `period: BetaSpendLimitPeriod`

      Period this row's effective limit and spend are reported for.

    - `period_to_date_spend: string`

      The member's spend so far in the current period, as a non-negative decimal string in the minor unit of `currency` (cents for USD). May carry fractional minor units up to three decimal places (e.g. `"12050.5"`) — metered usage is not rounded to whole cents. Reads as `"0"` when the spend reading is temporarily unavailable.

    - `scope: BetaSpendLimitUserScope or BetaSpendLimitSeatTierScope or BetaSpendLimitRBACGroupScope or 4 more`

      - `BetaSpendLimitUserScope object`

        Scope selecting a single member of the organization.

        - `type: "user"`

          Scope type. Always `user` for this scope.

          default: user

        - `user_id: string`

          Tagged ID of the member the spend limit applies to.

      - `BetaSpendLimitSeatTierScope object`

        - `type: "seat_tier"`

          default: seat_tier

        - `seat_tier: string`

      - `BetaSpendLimitRBACGroupScope object`

        - `type: "rbac_group"`

          default: rbac_group

        - `rbac_group_id: string`

      - `BetaSpendLimitOrganizationServiceScope object`

        - `type: "organization_service"`

          default: organization_service

        - `service: string`

      - `BetaSpendLimitOrganizationScope object`

        - `type: "organization"`

          default: organization

      - `BetaSpendLimitWorkspaceScope object`

        Scope selecting one workspace of a Claude Console organization.

        - `type: "workspace"`

          Scope type. Always `workspace` for this scope.

          default: workspace

        - `workspace_id: string`

          Tagged ID of the workspace the spend limit applies to.

      - `BetaSpendLimitUsageTierScope object`

        Scope of the monthly spend cap Anthropic sets for a Claude Console
        organization from its usage tier, or a higher cap Anthropic granted the
        organization. Read-only; its `created_at` and `updated_at` are the
        organization's creation time, so `amount` can change while `updated_at` stays
        the same.

        - `type: "usage_tier"`

          Scope type. Always `usage_tier` for this scope.

          default: usage_tier

    - `source: BetaSpendLimitUserScope or BetaSpendLimitSeatTierScope or BetaSpendLimitRBACGroupScope or 4 more`

      - `BetaSpendLimitUserScope object`

        Scope selecting a single member of the organization.

      - `BetaSpendLimitSeatTierScope object`

      - `BetaSpendLimitRBACGroupScope object`

      - `BetaSpendLimitOrganizationServiceScope object`

      - `BetaSpendLimitOrganizationScope object`

      - `BetaSpendLimitWorkspaceScope object`

        Scope selecting one workspace of a Claude Console organization.

      - `BetaSpendLimitUsageTierScope object`

        Scope of the monthly spend cap Anthropic sets for a Claude Console
        organization from its usage tier, or a higher cap Anthropic granted the
        organization. Read-only; its `created_at` and `updated_at` are the
        organization's creation time, so `amount` can change while `updated_at` stays
        the same.

    - `spend_limit_id: string`

  - `status: BetaSpendLimitIncreaseRequestStatus`

    - `"approved"`

    - `"denied"`

    - `"pending"`

## Example

```bash
curl https://api.anthropic.com/v1/organizations/spend_limit_increase_requests/$SPEND_LIMIT_INCREASE_REQUEST_ID \
    -H 'anthropic-version: 2026-10-21' \
    -H "Authorization: Bearer $ANTHROPIC_API_KEY"
```

### Response (200)

```json
{
  "id": "id",
  "actor": {
    "deleted": true,
    "email_address": "email_address",
    "name": "name",
    "type": "user_actor",
    "user_id": "user_01WxYzAbCdEfGhJkMnPqRsTu"
  },
  "created_at": "2019-12-27T18:11:19.117Z",
  "period": "daily",
  "resolution": {
    "type": "decision"
  },
  "resolved_at": "2019-12-27T18:11:19.117Z",
  "resolved_by": {
    "deleted": true,
    "email_address": "email_address",
    "name": "name",
    "type": "user_actor",
    "user_id": "user_01WxYzAbCdEfGhJkMnPqRsTu"
  },
  "spend_summary": {
    "actor": {
      "deleted": true,
      "email_address": "email_address",
      "name": "name",
      "type": "user_actor",
      "user_id": "user_01WxYzAbCdEfGhJkMnPqRsTu"
    },
    "amount": "50000",
    "auto_raise": {
      "expires_at": "2019-12-27T18:11:19.117Z",
      "reverts_to": {
        "amount": "50000",
        "type": "amount"
      },
      "spend_limit_increase_request_id": "spend_limit_increase_request_id"
    },
    "currency": "USD",
    "period": "daily",
    "period_to_date_spend": "12050.5",
    "scope": {
      "type": "user",
      "user_id": "user_01WxYzAbCdEfGhJkMnPqRsTu"
    },
    "source": {
      "type": "user",
      "user_id": "user_01WxYzAbCdEfGhJkMnPqRsTu"
    },
    "spend_limit_id": "spend_limit_id"
  },
  "status": "approved",
  "type": "spend_limit_increase_request"
}
```