---
title: Get Token Usage By Dimension
url: https://platform.claude.com/docs/en/api/beta/organization/analytics/usage/list
---

# Get Token Usage By Dimension

**GET** `/v1/organizations/analytics/usage`

Get token usage across a date range, broken out by dimension.

Returns one row per combination of the requested `group_by[]`
dimensions (and time bucket, when `time_bucket_width` is set) that has
usage in the range, ranked by the `order_by` metric or ordered by time
bucket; every combination is returned across pages. With no `group_by[]`
and no `time_bucket_width`, a single row aggregates the whole range.
Includes all usage, whether or not it is attributable to a seat user.
Requires an API key with the `read:analytics` scope, or an Admin API key.
This endpoint is in beta and is not available to organizations with HIPAA
readiness enabled: their API requests return a 400 error. A parent
organization's report across its child organizations leaves out the child
organizations that have HIPAA readiness enabled. If the parent has child
organizations and all of them have HIPAA readiness enabled, the request
returns a 400 error.

## Query parameters

- `starting_at: string`

  Start of range, inclusive. RFC 3339 tz-aware. Must be no earlier than 2026-01-01T00:00:00Z and, on the first page, on a UTC day no more than 456 days before the current UTC day.

  format: date-time

- `"actor_ids[]": optional array of string`

  Filter to usage attributed to specific identities, by tagged ID: a `user_...`, `svac_...` (service account), or `apikey_...` ID. An `apikey_` entry matches only usage attributed to the key itself, not usage on that key attributed to a user or service account (use `api_key_ids[]` for every request a key authenticated). Federated identities have no tagged ID; select them with `actor_types[]`. Use `group_by[]=actor` to break out per-identity values.

  maxItems: 100

- `"actor_types[]": optional array of BetaAnalyticsActorType`

  Filter to usage attributed to specific kinds of identity. Use `group_by[]=actor_type` to break out per-kind values.

  maxItems: 100

  - `"api_actor"`

  - `"federated_actor"`

  - `"service_account_actor"`

  - `"user_actor"`

- `"agent_ids[]": optional array of string`

  Filter to usage incurred by sessions of specific Claude Managed Agents agents. Use `group_by[]=agent_id` to break out per-agent values.

  maxItems: 100

- `"api_key_ids[]": optional array of string`

  Filter to usage authenticated by specific API keys, by tagged API key ID (`apikey_...`), whichever identity the usage is attributed to. Include an empty entry (`api_key_ids[]=`) to also match usage that no API key authenticated. Use `group_by[]=api_key_id` to break out per-key values; usage without a key has a null `api_key_id`.

  maxItems: 100

- `"claude_project_ids[]": optional array of string`

  Filter to usage in specific claude.ai Projects, by Project ID (for example `claude_proj_...` or `chan_...`), matched exactly. Usage outside a Project never matches. Use `group_by[]=claude_project_id` to break out per-Project values.

  maxItems: 100

- `"claude_tag_categories[]": optional array of BetaAnalyticsClaudeTagCategory`

  Filter to Claude Tag (Claude in Slack) usage in specific spend categories. Usage with no category never matches. Use `group_by[]=claude_tag_category` to break out per-category values.

  maxItems: 100

  - `"dm"`

  - `"engaged"`

  - `"monitoring"`

  - `"proactive"`

  - `"scheduled"`

- `"claude_tag_user_ids[]": optional array of string`

  Filter to Claude Tag (Claude in Slack) usage attributed to specific Slack users, by Slack user ID (for example `U0123ABCDEF`), not claude.ai user ID. Usage that is not Claude Tag, and Claude Tag usage not attributed to a single user, never matches. Use `group_by[]=claude_tag_user_id` to break out per-user values.

  maxItems: 100

- `"context_windows[]": optional array of BetaAnalyticsContextWindow`

  Filter to specific context-window pricing tiers. Use `group_by[]=context_window` to break out per-tier values.

  maxItems: 100

  - `"0-200k"`

  - `"200k-1M"`

- `"deployment_ids[]": optional array of string`

  Filter to usage incurred by Claude Managed Agents sessions that specific deployments started. Use `group_by[]=deployment_id` to break out per-deployment values.

  maxItems: 100

- `ending_at: optional string`

  End of range, exclusive. Required when `time_bucket_width` is set. Without `time_bucket_width`, defaults to the earlier of now and `starting_at` + 31 days. The range may span at most 31 days. With `claude_project_id` or a tag in `group_by[]`, the limit can be lower and `ending_at` can be required: see the `claude_project_id` row field and `group_by[]`. A `starting_at` or `ending_at` in the last second of a minute, such as 23:59:59, counts as the start of the next minute.

  format: date-time

- `"environment_ids[]": optional array of string`

  Filter to usage incurred by Claude Managed Agents sessions that ran in specific environments. Use `group_by[]=environment_id` to break out per-environment values.

  maxItems: 100

- `exclude_deleted_users: optional boolean`

  If true, omit rows whose `actor` is a `user_actor` with `deleted: true`. Requires `group_by[]=actor`. Rows for other actor types, and rows whose `actor` is null, are always kept. A page may contain fewer than `limit` rows; use `has_more` and `next_page` to paginate as usual.

  default: false

- `"group_by[]": optional array of BetaAnalyticsUsageGroupBy or string`

  Dimensions to break usage out by (at most 5): one row per combination of their values with usage in the range (and per time bucket, when `time_bucket_width` is set), every combination returned across pages rather than a capped top set. When omitted, a single row aggregates the whole range. Also takes up to 5 claude.ai Project tags, as `tags.claude_project[<key>]`, such as `tags.claude_project[cost_code]`; these don't count toward the 5 dimensions. `tags.claude_apps[<key>]` tags work the same way, and the two kinds share the limit of 5. A `tags.claude_apps[<key>]` tag shows the chat or session's value for usage with no `claude_project_id`, and otherwise the Project's value. If the Project has no value for the key, it's null. A value set on a chat or session while it's in that Project may or may not count. With `time_bucket_width` "1h" or "1m", `group_by[]` takes only 1 tag. Grouping by a tag has the date-range limits given on the `claude_project_id` row field, and cannot be combined with `group_by[]=rbac_group_id` or the `rbac_group_ids[]` filter. For those date-range limits, one `tags.claude_apps[<key>]` key counts as grouping by Project. Beside `claude_project_id`, it needs daily buckets or none. Beside a Project tag or another `tags.claude_apps[<key>]` key, it counts as another dimension for those limits, though not toward the 5 dimensions. For a parent organization's API key, or where the organization can't use these tags, a request that groups by one gets a 400.

  maxItems: 100

  - `BetaAnalyticsUsageGroupBy = "actor" or "actor_type" or "agent_id" or 18 more`

    - `"actor"`

    - `"actor_type"`

    - `"agent_id"`

    - `"api_key_id"`

    - `"claude_project_id"`

    - `"claude_tag_category"`

    - `"claude_tag_user_id"`

    - `"context_window"`

    - `"deployment_id"`

    - `"environment_id"`

    - `"inference_geo"`

    - `"model"`

    - `"organization_id"`

    - `"product"`

    - `"rbac_group_id"`

    - `"service_tier"`

    - `"session_id"`

    - `"slack_channel_id"`

    - `"speed"`

    - `"user_profile_id"`

    - `"workspace_id"`

  - `string`

- `"inference_geos[]": optional array of BetaAnalyticsInferenceGeoFilter`

  Filter to specific inference regions. `not_available` matches rows where the region is unset. Use `group_by[]=inference_geo` to break out per-region values.

  maxItems: 100

  - `"global"`

  - `"not_available"`

  - `"us"`

- `limit: optional number`

  Number of rows per page (1-1000, default 20). `cost_type`/`token_type` fan-out rows (cost endpoint only) do not count toward this limit, so `data` can exceed it.

  default: 20, minimum: 1, maximum: 1000

- `"models[]": optional array of string`

  Models to include. Defaults to all models. Use `group_by[]=model` to break out per-model values.

  maxItems: 100

- `order: optional BetaAnalyticsUsageCostSortOrder`

  Sort direction of the `order_by` metric, or of the time buckets when `order_by` is `time` and `time_bucket_width` is set. Defaults to `desc`.

  - `"asc"`

  - `"desc"`

- `order_by: optional BetaAnalyticsUsageOrderBy`

  Row order. A metric ranks rows by that metric in the `order` direction. `time` orders rows by time bucket in the `order` direction (newest first by default) and, within a bucket, by `total_tokens`, highest first. `time` takes effect only with `time_bucket_width`; without it, `time` is the same as `total_tokens`. Defaults to `total_tokens`.

  - `"output_tokens"`

  - `"requests"`

  - `"time"`

  - `"total_tokens"`

  - `"uncached_input_tokens"`

- `"organization_ids[]": optional array of string`

  Filter a parent organization's report to specific child organizations, by organization UUID or `org_` ID; an ID that is not one of its child organizations matches nothing. The report leaves out child organizations with HIPAA readiness enabled, and naming one returns a 400 error. Requires an API key created at the parent organization level. Use `group_by[]=organization_id` to break out per-organization values.

  maxItems: 100

- `page: optional string`

  Opaque cursor from a previous response's `next_page` field.

- `"products[]": optional array of BetaAnalyticsUsageCostProductFilter`

  Product surfaces to include. Defaults to all products.

  maxItems: 100

  - `"chat"`

  - `"chat_cowork_unified"`

  - `"claude_code"`

  - `"claude_console"`

  - `"claude_design"`

  - `"claude_in_chrome"`

  - `"claude_meetings"`

  - `"claude_tag"`

  - `"cowork"`

  - `"managed_agents_api"`

  - `"message_batches_api"`

  - `"messages_api"`

  - `"office_agent"`

  - `"science"`

- `"rbac_group_ids[]": optional array of string`

  Filter to usage attributed to specific RBAC groups. Accepts tagged RBAC group IDs (`rbac_group_...`) or bare group UUIDs. A row matches when the user belonged to any of the listed groups on the (UTC) day the usage occurred; usage with no group attribution never matches.

  maxItems: 100

- `"service_tiers[]": optional array of BetaAnalyticsServiceTier`

  Filter to specific service tiers. Use `group_by[]=service_tier` to break out per-tier values.

  maxItems: 100

  - `"batch"`

  - `"flex"`

  - `"flex_discount"`

  - `"priority"`

  - `"priority_on_demand"`

  - `"standard"`

- `"session_ids[]": optional array of string`

  Filter to usage incurred by specific Claude Managed Agents sessions, by tagged session ID (`sesn_...`). Use `group_by[]=session_id` to break out per-session values.

  maxItems: 100

- `"slack_channel_ids[]": optional array of string`

  Filter to usage originating from specific Slack channels. Use `group_by[]=slack_channel_id` to break out per-channel values.

  maxItems: 100

- `"speeds[]": optional array of BetaAnalyticsSpeed`

  Filter to fast or standard inference mode. Use `group_by[]=speed` to break out per-mode values.

  maxItems: 100

  - `"fast"`

  - `"standard"`

- `tags: optional object`

  Filters by tag value. `tags[claude_project][cost_code][]=CC4410` matches the tags of the claude.ai Project the usage ran in. `tags[claude_apps][cost_code][]=CC4410` matches the value that `tags.claude_apps[cost_code]` shows in `group_by[]`. Values for one key combine with OR, and different keys combine with AND. An empty value matches usage with no value for that key. A request may hold at most 20 values across all keys. A filter's keys and values are part of the URL, so they can appear in request logs. For a parent organization's API key, or where the organization can't use these tags, a request with this filter gets a 400.

  - `claude_apps: optional map[array of string]`

  - `claude_project: optional map[array of string]`

- `time_bucket_width: optional BetaAnalyticsTimeBucketWidth`

  Time-bucket granularity. When set, rows are returned per time bucket (one per bucket and dimension combination with usage) and each row's `starting_at` and `ending_at` are that bucket's bounds; the time bucket counts toward `limit`. `ending_at` is required when `time_bucket_width` is set, and with `time_bucket_width="1m"` the range may span at most 24 hours, or 6 hours when `group_by[]` has `claude_project_id` or a tag. When omitted, each row aggregates the requested range with `starting_at` and `ending_at` each rounded down to the hour.

  - `"1d"`

  - `"1h"`

  - `"1m"`

- `"user_profile_ids[]": optional array of string`

  Filter to usage attributed to specific user profiles, by tagged user profile ID (`uprof_...`). Use `group_by[]=user_profile_id` to break out per-profile values.

  maxItems: 100

- `"workspace_ids[]": optional array of string`

  Filter to usage in specific workspaces, by tagged workspace ID (`wrkspc_...`). Use `group_by[]=workspace_id` to break out per-workspace values.

  maxItems: 100

## Headers

- `"anthropic-version": optional string`

  The version of the Claude API you want to use.

  Read more about versioning and our version history [here](https://platform.claude.com/docs/en/api/versioning?sdk=http).

- `"anthropic-beta": array of AnthropicBeta`

  This endpoint is in beta: requests must send `analytics-usage-cost-2026-08-24` in this header.

  - `string`

  - `"computer-use-2024-10-22"`

  - `"computer-use-2025-01-24"`

  - `"output-128k-2025-02-19"`

  - `"mcp-client-2025-04-04"`

  - `"mcp-client-2025-11-20"`

  - `"dev-full-thinking-2025-05-14"`

  - `"interleaved-thinking-2025-05-14"`

  - `"code-execution-2025-05-22"`

  - `"context-1m-2025-08-07"`

  - `"context-management-2025-06-27"`

  - `"model-context-window-exceeded-2025-08-26"`

  - `"fast-mode-2026-02-01"`

  - `"output-300k-2026-03-24"`

  - `"user-profiles-2026-03-24"`

  - `"user-profiles-2026-08-18"`

  - `"user-profiles-2026-09-04"`

  - `"advisor-tool-2026-03-01"`

  - `"managed-agents-2026-04-01"`

  - `"dreaming-2026-04-21"`

  - `"thinking-token-count-2026-05-13"`

  - `"server-side-fallback-2026-06-01"`

  - `"server-side-fallback-2026-07-01"`

  - `"fallback-credit-2026-06-01"`

  - `"fallback-credit-2026-07-01"`

  - `"agent-memory-2026-07-22"`

  - `"mid-conversation-tool-changes-2026-07-01"`

  - `"compact-2026-01-12"`

  - `"computer-use-2025-11-24"`

  - `"mcp-tunnels-2026-06-22"`

  - `"structured-outputs-2025-11-13"`

  - `"task-budgets-2026-03-13"`

  - `"thinking-display-updates-2026-08-18"`

  - `"mid-conversation-output-config-2026-07-01"`

  - `"thinking-binding-controls-2026-08-01"`

  - `"mid-conversation-system-clear-at-2026-08-21"`

  - `"compact-2026-09-04"`

  - `"inline-tools-2026-09-15"`

  - `"mcp-client-2026-09-15"`

  - `"ce-plugins-2026-09-01"`

  - `"spend-limit-reads-2026-09-26"`

  - `"telemetry-destinations-2026-08-11"`

  - `"webhooks-2026-10-07"`

  - `"admin-user-sign-out-2026-10-08"`

  - `"message-threads-2026-08-12"`

  - `"analytics-usage-cost-2026-08-24"`

  - `"experimental-claude-tag-2026-10-21"`

  - `"admin-ip-allowlist-2026-10-22"`

  - `"ce-claude-code-managed-settings-2026-10-06"`

  - `"ce-connectors-2026-09-16"`

  - `"ce-project-tags-2026-10-09"`

  - `"efs-2026-10-01"`

  - `"google-managed-data-controls-2026-09-01"`

  - `"mcp-client-2026-11-21"`

  - `"platform-efs-attestation-2026-11-05"`

  - `"resumption-2026-10-08"`

  - `"thinking-display-titles-2026-12-01"`

  - `"user-profiles-billing-2026-10-01"`

## Returns

- `data: array of BetaAnalyticsUsageItem`

  Rows for this page, in the order set by `order_by` and `order`: one per combination of the `group_by[]` dimensions (and per time bucket, when `time_bucket_width` is set) with usage or cost in the range, or a single row when neither is set. Rows split out by `cost_type` or `token_type` (cost endpoint only) stay adjacent and are ranked as one unit.

  - `ending_at: string`

    End of the period this row covers (exclusive), as an RFC 3339 UTC timestamp: the end of the row's time bucket when a time-bucket width is set; otherwise the requested `ending_at` (or, when omitted, the earlier of now and `starting_at` plus 31 days) rounded down to the hour, because without a time bucket the report covers whole hours.

    format: date-time

  - `group: BetaAnalyticsUsageGroup`

    The dimension values this row's usage is broken out by.

    - `actor: BetaAnalyticsActor or null`

      The identity the usage is attributed to: the user if one is attributed, else the service account, else the federated (cloud-platform) identity, else the API key. Populated only when `actor` is in `group_by[]`; null for usage with no attributable identity, and for users' and federated identities' usage when the reader is a member who can see only some workspaces. Distinct identities the server cannot render also read null, each as its own row.

      - `BetaAnalyticsReportUserActor object`

        - `type: "user_actor"`

          Actor type. Always `"user_actor"`.

        - `deleted: boolean`

          True when the account has been deleted, or when the user is no longer a member of the organization or its associated organizations (for example, their membership was removed or they were deprovisioned via your identity provider). `email_address` and `name` follow the rules described on those fields. The `user_id` is still populated for reconciliation.

        - `email_address: string or null`

          The user's current email address, including for most users who are no longer members of the organization. Null when the account has been deleted and for system-minted service accounts. Can also be withheld (null) for a user who is no longer a member.

        - `name: string or null`

          The user's current full name. `"Deleted User"` when the account has been deleted, or when the user is no longer a member and the organization hides removed users' names. Otherwise null when the user has not set one, or when `email_address` is withheld.

        - `user_id: string`

          Tagged user ID.

      - `BetaAnalyticsServiceAccountActor object`

        - `type: "service_account_actor"`

        - `service_account_id: string`

          Tagged service account ID.

      - `BetaAnalyticsFederatedActor object`

        - `type: "federated_actor"`

        - `provider: BetaAnalyticsFederatedActorProvider`

          The trusted provider that asserted the caller's identity.

          - `BetaAnalyticsFederatedActorAWSProvider object`

            - `type: "aws"`

            - `account_id: string`

              The AWS account the organization is bound to.

            - `signed_principal: string`

              The AWS-signed ARN of the IAM principal that made the requests.

          - `BetaAnalyticsFederatedActorAzureProvider object`

            - `type: "azure"`

            - `subscription_id: string`

              The Azure subscription the organization is bound to.

          - `BetaAnalyticsFederatedActorGCPProvider object`

            - `type: "gcp"`

            - `project_number: string`

              The Google Cloud project the organization is bound to.

          - `BetaAnalyticsFederatedActorOIDCProvider object`

            - `type: "oidc"`

            - `issuer: string or null`

              The federation issuer's URL.

        - `subject: string or null`

          The provider's identifier for the caller: on `aws`, the IAM principal ARN (one role is one actor across its sessions); on `gcp`, the caller's IAM principal identifier as Google Cloud reports it, such as `serviceAccount:<email>`, `user:<email>`, or a `principal://...` URI.

      - `BetaAnalyticsAPIActor object`

        - `type: "api_actor"`

        - `api_key_id: string`

          Tagged API key ID.

    - `actor_type: BetaAnalyticsActorType or null`

      Kind of identity the usage is attributed to; matches `actor.type` when `actor` is set. Populated only when `actor_type` is in `group_by[]`.

      - `"api_actor"`

      - `"federated_actor"`

      - `"service_account_actor"`

      - `"user_actor"`

    - `agent_id: string or null`

      Claude Managed Agents agent whose session incurred the usage. Populated only when `agent_id` is in `group_by[]`; null for usage outside a managed session.

    - `api_key_id: string or null`

      API key that authenticated the requests, as a tagged API key ID, whichever identity `actor` resolves to. Populated only when `api_key_id` is in `group_by[]`; null for usage not authenticated by an API key.

    - `claude_project_id: string or null`

      claude.ai Project the usage ran in, as its Project ID (for example `claude_proj_...` or `chan_...`), never the Project name. Claude Enterprise organizations only: where the organization can't use this dimension, a request that groups or filters by it gets a 400. Null unless `claude_project_id` is in `group_by[]`; also null for usage outside a Project, for products that do not record a Project, for most usage from before Project IDs were captured, and for some usage that had no Project assigned when it ran. Grouping by it cannot be combined with `group_by[]=rbac_group_id` or the `rbac_group_ids[]` filter. Grouped only by it, by Project tags, or by both (on `/cost`, `cost_type` and `token_type` don't count as other dimensions), the date range may span at most 3 days with `time_bucket_width` "1h" and at most 6 hours with "1m"; a parent organization's API key can group by it only with daily buckets or none, and can't group by a Project tag. Grouping by it or a Project tag with any other dimension needs daily buckets or none, an `ending_at`, and a date range of at most 3 days; a parent organization's API key can't group that way.

    - `claude_tag_category: BetaAnalyticsClaudeTagCategory or null`

      Claude Tag (Claude in Slack) spend category: `engaged` (a person addressed Claude in a channel or thread), `proactive` (Claude responded without being addressed), `scheduled` (a scheduled routine ran), `monitoring` (Claude watching a channel it was asked to monitor), or `dm` (direct messages with Claude). Populated only when `claude_tag_category` is in `group_by[]`; null for usage that is not Claude Tag. New categories may be added over time.

      - `"dm"`

      - `"engaged"`

      - `"monitoring"`

      - `"proactive"`

      - `"scheduled"`

    - `claude_tag_user_id: string or null`

      Slack user ID (for example `U0123ABCDEF`) of the member the Claude Tag (Claude in Slack) usage is attributed to, not a claude.ai user ID. Populated only when `claude_tag_user_id` is in `group_by[]`; null for usage that is not Claude Tag and for Claude Tag usage that is not attributed to a single user (for example `monitoring`, and `proactive` usage Claude initiated), so per-user rows can sum to less than the Claude Tag total. Cannot be combined with `group_by[]=rbac_group_id` or the `rbac_group_ids[]` filter.

    - `context_window: BetaAnalyticsContextWindow or null`

      Context-window pricing tier of the usage or cost. Null unless `context_window` is in `group_by[]`; it can also be null on grouped rows with no context-window tier, such as code execution.

      - `"0-200k"`

      - `"200k-1M"`

    - `deployment_id: string or null`

      Deployment that started the Claude Managed Agents session. Populated only when `deployment_id` is in `group_by[]`; null for usage outside a managed session and for sessions no deployment started.

    - `environment_id: string or null`

      Claude Managed Agents environment the session ran in. Populated only when `environment_id` is in `group_by[]`; null for usage outside a managed session.

    - `inference_geo: BetaAnalyticsUsageCostInferenceGeo or null`

      Inference region of the usage or cost. Null unless `inference_geo` is in `group_by[]`; it can also be null on grouped rows where the region is not set (the rows that `inference_geos[]=not_available` matches).

      - `"global"`

      - `"us"`

    - `model: string or null`

      Model that produced the usage or cost, as a model name in the form the `models[]` filter accepts (for example, `claude-opus-5-5`). Null unless `model` is in `group_by[]`; it can also be null on grouped rows whose usage or cost is not attributed to a specific model, such as code execution or some flat fees.

    - `organization_id: string or null`

      UUID of the child organization the usage belongs to, on a parent organization's report across its children. Null unless `organization_id` is in `group_by[]`.

    - `product: string or null`

      Product surface that produced the usage or cost. Null unless product is in `group_by[]`; it can also be null on grouped rows whose usage cannot be attributed to a known surface. Values include `chat`, `claude_code`, `cowork`, `office_agent`, `claude_in_chrome`, `claude_design`, `claude_tag`, `chat_cowork_unified`, `claude_meetings`, and `science`. `claude_tag` is Claude Tag, the Claude product in Slack. `chat_cowork_unified` is Chat and Cowork unified, Cowork's features inside claude.ai chat: chat and Cowork usage by a member who has it turned on is reported under this value instead of `chat` or `cowork`. It is accepted as a filter only where Chat and Cowork unified is available. `claude_meetings` is work that Claude Meetings runs for the organization rather than for a user account. Some of that work is reported under `claude_code` instead, including work from before the organization's reports began to show `claude_meetings`. Other Claude Meetings usage, such as Claude using a member's connectors in a meeting, is reported as a member's own usage and not under `claude_meetings`. `science` is Claude Science. Use of the Claude Science plugin in chat and Cowork can be reported under `chat`, `cowork`, or `chat_cowork_unified` instead. `cc_security_autopatch` is work that Claude Security runs for the organization. Some unattributed usage is reported as "other".

    - `rbac_group_id: string or null`

      RBAC group (team) the usage is attributed to, in the public tagged `rbac_group_...` spelling — the same spelling the activity resources use for this key, so the same team has one id across resources and it round-trips as an `rbac_group_ids[]` filter value. Populated only when `rbac_group_id` is in `group_by[]`. Any-membership semantics: a user in several groups contributes their full usage to each of those groups' rows, so the named-group rows overlap and their sum can exceed the org total. A null value is the single unassigned row: users in no group on that (UTC) day. For the true org total, run the same query without `group_by[]`.

    - `service_tier: BetaAnalyticsServiceTier or null`

      Service tier the usage was served at. Populated only when `service_tier` is in `group_by[]`; null for usage with no service tier (for example, code execution).

      - `"batch"`

      - `"flex"`

      - `"flex_discount"`

      - `"priority"`

      - `"priority_on_demand"`

      - `"standard"`

    - `session_id: string or null`

      Claude Managed Agents session that incurred the usage. Populated only when `session_id` is in `group_by[]`; null for usage outside a managed session.

    - `slack_channel_id: string or null`

      Slack channel the usage originated from. Populated only when `slack_channel_id` is in `group_by[]`; null for usage outside Slack, for some Claude Tag usage that has no channel recorded, and for usage recorded before channel attribution was enabled.

    - `speed: BetaAnalyticsSpeed or null`

      Inference speed mode of the usage or cost: `fast` or `standard`. Null unless `speed` is in `group_by[]`.

      - `"fast"`

      - `"standard"`

    - `tags: map[map[string]] or null`

      The row's value for each tag in `group_by[]`, under its namespace, as in `{"claude_project": {"cost_code": "CC4410"}}`. A value is null for usage with no value for that key. Keys match ignoring case, so a row's key can differ in case from the key you sent. Under `claude_apps`, a value that isn't one of the key's values shows as `anthropic:unknown:<id>`, where `<id>` is the value's ID, or as `anthropic:unknown` if it has no ID. You can filter on these labels. Null unless a tag is in `group_by[]`.

    - `user_profile_id: string or null`

      User profile the usage was attributed to, as a tagged `uprof_` ID. Populated only when `user_profile_id` is in `group_by[]`; null for usage that named no profile.

    - `workspace_id: string or null`

      Workspace the usage occurred in, as a tagged workspace ID, including a Claude Platform organization's default workspace. Populated only when `workspace_id` is in `group_by[]`; null for usage in a Claude Enterprise organization's default workspace, which is its only workspace.

  - `starting_at: string`

    Start of the period this row covers (inclusive), as an RFC 3339 UTC timestamp: the start of the row's time bucket when a time-bucket width is set, otherwise the requested `starting_at` rounded down to the hour.

    format: date-time

  - `usage: BetaAnalyticsUsageMetrics`

    Token usage for this row.

    - `cache_creation: BetaCacheCreation`

      The number of input tokens for cache creation.

      - `ephemeral_1h_input_tokens: number`

        The number of input tokens used to create the 1 hour cache entry.

        default: 0, minimum: 0

      - `ephemeral_5m_input_tokens: number`

        The number of input tokens used to create the 5 minute cache entry.

        default: 0, minimum: 0

    - `cache_read_input_tokens: number`

      The number of input tokens read from the cache.

    - `output_tokens: number`

      The number of output tokens generated.

    - `requests: number or null`

      Number of API requests in this row's scope. For sandbox / code-execution events, this counts execution spans rather than HTTP requests (these rows surface with `product: null`).

    - `server_tool_use: BetaAnalyticsServerToolUse`

      Server-side tool usage metrics.

      - `web_search_requests: number`

        The number of web search requests made.

    - `total_tokens: number`

      Total token count across all token types. This is the value the default `order_by` (`total_tokens`) sorts on.

    - `uncached_input_tokens: number`

      The number of uncached input tokens processed.

- `data_refreshed_at: string or null`

  RFC 3339 timestamp of the export this response was served from. Null when no export yet covers any part of the requested range, in which case `data` is empty. Data beyond this watermark is incomplete; for stable results, set `ending_at` to this value or earlier. Data is typically refreshed every 4 hours. Values can be revised as late events arrive and reconciliation runs, until about 7 days after the end of the calendar month the usage falls in; for example, values for October 1 can change until about November 7.

  format: date-time

- `has_more: boolean`

  Whether another page is available. When true, pass `next_page` as the `page` parameter to fetch it.

- `next_page: string or null`

  Opaque cursor for the next page, or null when `has_more` is false. Pass it as the `page` parameter, keeping the other parameters unchanged. A cursor can expire after the underlying data refreshes; the request then returns HTTP 410 and pagination must restart from the first page.

## Errors

Any method can also return the general [HTTP errors](https://platform.claude.com/docs/en/api/errors?sdk=http).

Each code below is the value of `error.details.error_code` in the response body.

- `cmek_key_disabled` (HTTP status 400)

  The workspace's customer-managed encryption key is disabled or revoked. Re-enable the key, then retry.

## Example

```bash
curl -G https://api.anthropic.com/v1/organizations/analytics/usage \
    -H 'anthropic-version: 2026-10-21' \
    -H 'anthropic-beta: analytics-usage-cost-2026-08-24' \
    -H "Authorization: Bearer $ANTHROPIC_API_KEY" \
    -d 'starting_at=2026-09-01T00:00:00Z'
```

### Response (200)

```json
{
  "data": [
    {
      "ending_at": "2026-10-01T00:00:00Z",
      "group": {
        "actor": {
          "deleted": false,
          "email_address": "user@example.com",
          "name": "Jane Doe",
          "type": "user_actor",
          "user_id": "user_01WxYzAbCdEfGhJkMnPqRsTu"
        },
        "actor_type": "user_actor",
        "agent_id": "agent_01VHd3EAGJ6PLkP9LM7DDu3f",
        "api_key_id": "apikey_01BcDeFgHjKmNpQrStUvWxYz",
        "claude_project_id": "claude_proj_01Nm7PqRsTuVwXyZaBcDeFgH",
        "claude_tag_category": "dm",
        "claude_tag_user_id": "U0123ABCDEF",
        "context_window": "0-200k",
        "deployment_id": "depl_01JFC6ihzZHtAuyHsaENdJhY",
        "environment_id": "env_017oTjuGedHtjhJauVC5xGJD",
        "inference_geo": "global",
        "model": "claude-opus-5-5",
        "organization_id": "12345678-1234-5678-1234-567812345678",
        "product": "chat",
        "rbac_group_id": "rbac_group_012rppKaSVsmTo6NqRDXQXNF",
        "service_tier": "standard",
        "session_id": "sesn_0187kPDyNCwibNNvfaPEApCJ",
        "slack_channel_id": "C0123ABCDEF",
        "speed": "fast",
        "tags": {
          "foo": {
            "foo": "string"
          }
        },
        "user_profile_id": "uprof_01M33NeYUQK2WV9PpYcsPHLi",
        "workspace_id": "wrkspc_01AbCdEfGhJkLmNpQrStUvWx"
      },
      "starting_at": "2026-09-01T00:00:00Z",
      "usage": {
        "cache_creation": {
          "ephemeral_1h_input_tokens": 0,
          "ephemeral_5m_input_tokens": 0
        },
        "cache_read_input_tokens": 3200000,
        "output_tokens": 891000,
        "requests": 128,
        "server_tool_use": {
          "web_search_requests": 10
        },
        "total_tokens": 5375500,
        "uncached_input_tokens": 1284500
      }
    }
  ],
  "data_refreshed_at": "2026-10-01T04:02:11Z",
  "has_more": true,
  "next_page": "next_page"
}
```

## Example (Claude Platform on AWS)

```bash
curl -G https://aws-external-anthropic.$AWS_REGION.api.aws/v1/organizations/analytics/usage \
    -H 'anthropic-version: 2026-10-21' \
    -H 'anthropic-beta: analytics-usage-cost-2026-08-24' \
    --aws-sigv4 "aws:amz:$AWS_REGION:aws-external-anthropic" \
    --user "$AWS_ACCESS_KEY_ID:$AWS_SECRET_ACCESS_KEY" \
    -H "x-amz-security-token: $AWS_SESSION_TOKEN" \
    -H "anthropic-workspace-id: $ANTHROPIC_AWS_WORKSPACE_ID" \
    -d 'starting_at=2026-09-01T00:00:00Z'
```

## Example (Google Cloud, Anthropic managed)

```bash
curl -G https://claude.googleapis.com/v1/projects/$ANTHROPIC_GOOGLE_CLOUD_PROJECT/locations/global/claudeOrganization/invoke/v1/organizations/analytics/usage \
    -H 'anthropic-version: 2026-10-21' \
    -H 'anthropic-beta: analytics-usage-cost-2026-08-24' \
    -H "Authorization: Bearer $(gcloud auth application-default print-access-token)" \
    -d 'starting_at=2026-09-01T00:00:00Z'
```