---
title: Get Token Usage Over Time
url: https://platform.claude.com/docs/en/api/beta/organization/analytics/usage_report/list
---

# Get Token Usage Over Time

**GET** `/v1/organizations/analytics/usage_report`

[Legacy] Get token usage over time across a date range.

Returns token usage bucketed by minute, hour, or day, optionally broken down by one or more `group_by[]` dimensions, such as product or model. Available to organizations on a Claude Enterprise plan. Requires an API key with the `read:analytics` scope.

This endpoint is one of the legacy Claude Enterprise usage and cost reports. For new integrations, use [`GET /v1/organizations/analytics/usage`](https://platform.claude.com/docs/en/api/beta/organization/analytics/usage/list?sdk=http) in the Usage and Cost Analytics API instead. To move an existing integration, see [Migrate from the Claude Enterprise usage and cost reports](https://platform.claude.com/docs/en/manage-claude/usage-cost-analytics-api?sdk=http#migrate-from-enterprise-analytics-reports).

## Query parameters

- `starting_at: string`

  Start of range, inclusive. RFC 3339 tz-aware. Must be no earlier than 2026-01-01T00:00:00Z and, on the first page, on a UTC day no more than 456 days before the current UTC day.

  format: date-time

- `bucket_width: optional "1d" or "1h" or "1m"`

  Time bucket granularity.

  default: 1d

  - `"1d"`

  - `"1h"`

  - `"1m"`

- `"claude_tag_categories[]": optional array of BetaAnalyticsClaudeTagCategory`

  Filter to Claude Tag (Claude in Slack) usage in specific spend categories. Usage with no category never matches. Use `group_by[]=claude_tag_category` to break out per-category values.

  maxItems: 100

  - `"dm"`

  - `"engaged"`

  - `"monitoring"`

  - `"proactive"`

  - `"scheduled"`

- `"claude_tag_user_ids[]": optional array of string`

  Filter to Claude Tag (Claude in Slack) usage attributed to specific Slack users, by Slack user ID (for example `U0123ABCDEF`), not claude.ai user ID. Usage that is not Claude Tag, and Claude Tag usage not attributed to a single user, never matches. Use `group_by[]=claude_tag_user_id` to break out per-user values.

  maxItems: 100

- `"context_windows[]": optional array of BetaAnalyticsContextWindow`

  Filter to specific context-window pricing tiers. Use `group_by[]=context_window` to break out per-tier values.

  maxItems: 100

  - `"0-200k"`

  - `"200k-1M"`

- `ending_at: optional string`

  End of range, exclusive. When omitted, defaults to the earlier of now and `starting_at` + 31 days. The range may span at most 31 days. A `starting_at` or `ending_at` in the last second of a minute, such as 23:59:59, counts as the start of the next minute.

  format: date-time

- `"group_by[]": optional array of "claude_tag_category" or "claude_tag_user_id" or "context_window" or 6 more`

  Dimensions to break each time bucket out by. Defaults to no grouping (one total per bucket). Each bucket reports at most its top 100 groups; a group beyond that cap has no row in that bucket (there is no remainder row), so grouped buckets are not exhaustive when a dimension has more than 100 distinct values.

  maxItems: 100

  - `"claude_tag_category"`

  - `"claude_tag_user_id"`

  - `"context_window"`

  - `"inference_geo"`

  - `"model"`

  - `"product"`

  - `"rbac_group_id"`

  - `"slack_channel_id"`

  - `"speed"`

- `"inference_geos[]": optional array of BetaAnalyticsInferenceGeoFilter`

  Filter to specific inference regions. `not_available` matches rows where the region is unset. Use `group_by[]=inference_geo` to break out per-region values.

  maxItems: 100

  - `"global"`

  - `"not_available"`

  - `"us"`

- `limit: optional number`

  Maximum number of time buckets per page. Defaults and caps vary by `bucket_width` (`1d`: default 7, max 31; `1h`: default 24, max 168; `1m`: default 60, max 256).

  minimum: 1

- `"models[]": optional array of string`

  Models to include. Defaults to all models. Use `group_by[]=model` to break out per-model values.

  maxItems: 100

- `page: optional string`

  Opaque cursor from a previous response's `next_page` field.

- `"products[]": optional array of BetaAnalyticsProductFilter`

  Product surfaces to include. Defaults to all products. Use `group_by[]=product` to break out per-product values.

  maxItems: 100

  - `"chat"`

  - `"chat_cowork_unified"`

  - `"claude-tag"`

  - `"claude_code"`

  - `"claude_design"`

  - `"claude_in_chrome"`

  - `"claude_meetings"`

  - `"cowork"`

  - `"office_agent"`

  - `"science"`

- `"rbac_group_ids[]": optional array of string`

  Filter to usage attributed to specific RBAC groups. Accepts tagged RBAC group IDs (`rbac_group_...`) or bare group UUIDs. A row matches when the user belonged to any of the listed groups on the (UTC) day the usage occurred; usage with no group attribution never matches.

  maxItems: 100

- `"slack_channel_ids[]": optional array of string`

  Filter to usage originating from specific Slack channels. Use `group_by[]=slack_channel_id` to break out per-channel values.

  maxItems: 100

- `"speeds[]": optional array of "fast" or "standard"`

  Filter to fast or standard inference mode. Use `group_by[]=speed` to break out per-mode values.

  maxItems: 100

  - `"fast"`

  - `"standard"`

- `"user_ids[]": optional array of string`

  Filter to specific users by tagged user ID.

  maxItems: 100

## Headers

- `"anthropic-version": optional string`

  The version of the Claude API you want to use.

  Read more about versioning and our version history [here](https://platform.claude.com/docs/en/api/versioning?sdk=http).

## Returns

- `data: array of BetaAnalyticsUsageReportTimeBucket`

  Time buckets for this page, oldest first: one per `bucket_width` interval, including intervals with no data (their `results` list is empty). A page holds at most `limit` buckets.

  - `ending_at: string`

    End of the time bucket (exclusive) in RFC 3339 format.

    format: date-time

  - `results: array of BetaAnalyticsUsageBucketedResult`

    Rows for this time bucket. Empty when the bucket has no data; otherwise a single combined row when `group_by[]` is omitted, or one row per group (subject to the per-bucket group cap described on the `group_by[]` parameter).

    - `cache_creation: BetaCacheCreation`

      The number of input tokens for cache creation.

      - `ephemeral_1h_input_tokens: number`

        The number of input tokens used to create the 1 hour cache entry.

        default: 0, minimum: 0

      - `ephemeral_5m_input_tokens: number`

        The number of input tokens used to create the 5 minute cache entry.

        default: 0, minimum: 0

    - `cache_read_input_tokens: number`

      The number of input tokens read from the cache.

    - `claude_tag_category: BetaAnalyticsClaudeTagCategory or null`

      Claude Tag (Claude in Slack) spend category: `engaged` (a person addressed Claude in a channel or thread), `proactive` (Claude responded without being addressed), `scheduled` (a scheduled routine ran), `monitoring` (Claude watching a channel it was asked to monitor), or `dm` (direct messages with Claude). Populated only when `claude_tag_category` is in `group_by[]`; null for usage that is not Claude Tag. New categories may be added over time.

      - `"dm"`

      - `"engaged"`

      - `"monitoring"`

      - `"proactive"`

      - `"scheduled"`

    - `claude_tag_user_id: string or null`

      Slack user ID (for example `U0123ABCDEF`) of the member the Claude Tag (Claude in Slack) usage is attributed to, not a claude.ai user ID. Populated only when `claude_tag_user_id` is in `group_by[]`; null for usage that is not Claude Tag and for Claude Tag usage that is not attributed to a single user (for example `monitoring`, and `proactive` usage Claude initiated), so per-user rows can sum to less than the Claude Tag total. Cannot be combined with `group_by[]=rbac_group_id` or the `rbac_group_ids[]` filter.

    - `context_window: BetaAnalyticsContextWindow or null`

      Context-window pricing tier of the usage or cost. Null unless `context_window` is in `group_by[]`; it can also be null on grouped rows with no context-window tier, such as code execution.

      - `"0-200k"`

      - `"200k-1M"`

    - `inference_geo: "global" or "us" or null`

      Inference region of the usage or cost. Null unless `inference_geo` is in `group_by[]`; it can also be null on grouped rows where the region is not set (the rows that `inference_geos[]=not_available` matches).

      - `"global"`

      - `"us"`

    - `model: string or null`

      Model that produced the usage or cost, as a model name in the form the `models[]` filter accepts (for example, `claude-opus-5-5`). Null unless `model` is in `group_by[]`; it can also be null on grouped rows whose usage or cost is not attributed to a specific model, such as code execution or some flat fees.

    - `output_tokens: number`

      The number of output tokens generated.

    - `product: string or null`

      Product surface that produced the usage or cost. Null unless product is in `group_by[]`; it can also be null on grouped rows whose usage cannot be attributed to a known surface. Values include `chat`, `claude_code`, `cowork`, `office_agent`, `claude_in_chrome`, `claude_design`, `claude-tag`, `chat_cowork_unified`, `claude_meetings`, and `science`. `claude-tag` is Claude Tag, the Claude product in Slack. `chat_cowork_unified` is Chat and Cowork unified, Cowork's features inside claude.ai chat: chat and Cowork usage by a member who has it turned on is reported under this value instead of `chat` or `cowork`. It is accepted as a filter only where Chat and Cowork unified is available. `claude_meetings` is work that Claude Meetings runs for the organization rather than for a user account. Some of that work is reported under `claude_code` instead, including work from before the organization's reports began to show `claude_meetings`. Other Claude Meetings usage, such as Claude using a member's connectors in a meeting, is reported as a member's own usage and not under `claude_meetings`. `science` is Claude Science. Use of the Claude Science plugin in chat and Cowork can be reported under `chat`, `cowork`, or `chat_cowork_unified` instead. `cc_security_autopatch` is work that Claude Security runs for the organization. Some unattributed usage is reported as "other".

    - `rbac_group_id: string or null`

      RBAC group (team) the usage is attributed to, in the public tagged `rbac_group_...` spelling — the same spelling the activity resources use for this key, so the same team has one id across resources and it round-trips as an `rbac_group_ids[]` filter value. Populated only when `rbac_group_id` is in `group_by[]`. Any-membership semantics: a user in several groups contributes their full usage to each of those groups' rows, so the named-group rows overlap and their sum can exceed the org total. A null value is the single unassigned row: users in no group on that (UTC) day. For the true org total, run the same query without `group_by[]`.

    - `requests: number or null`

      Number of API requests in this row's scope. For sandbox / code-execution events, this counts execution spans rather than HTTP requests (these rows surface with `product: null`).

    - `server_tool_use: BetaAnalyticsServerToolUse`

      Server-side tool usage metrics.

      - `web_search_requests: number`

        The number of web search requests made.

    - `slack_channel_id: string or null`

      Slack channel the usage originated from. Populated only when `slack_channel_id` is in `group_by[]`; null for usage outside Slack, for some Claude Tag usage that has no channel recorded, and for usage recorded before channel attribution was enabled.

    - `speed: "fast" or "standard" or null`

      Inference speed mode of the usage or cost: `fast` or `standard`. Null unless `speed` is in `group_by[]`.

      - `"fast"`

      - `"standard"`

    - `uncached_input_tokens: number`

      The number of uncached input tokens processed.

  - `starting_at: string`

    Start of the time bucket (inclusive) in RFC 3339 format.

    format: date-time

- `data_refreshed_at: string or null`

  RFC 3339 timestamp of the newest data refresh this request reads, determined when the first page is served. Later pages return the same value unless the first page returned null. Null when no export yet covers any part of the requested range, in which case every bucket's `results` list is empty. Buckets beyond this watermark are incomplete; for stable results, set `ending_at` to this value or earlier. Data is typically refreshed every 4 hours. Values can be revised as late events arrive and reconciliation runs, until about 7 days after the end of the calendar month the usage falls in; for example, values for October 1 can change until about November 7.

  format: date-time

- `has_more: boolean`

  Whether another page is available. When true, pass `next_page` as the `page` parameter to fetch it.

- `next_page: string or null`

  Opaque cursor for the next page, or null when `has_more` is false. Pass it as the `page` parameter, keeping the other parameters unchanged. A cursor can expire after the underlying data refreshes; the request then returns HTTP 410 and pagination must restart from the first page.

- `organization_id: string`

  ID of the Organization.

## Example

```bash
curl -G https://api.anthropic.com/v1/organizations/analytics/usage_report \
    -H 'anthropic-version: 2026-10-21' \
    -H "Authorization: Bearer $ANTHROPIC_API_KEY" \
    -d 'starting_at=2026-09-01T00:00:00Z'
```

### Response (200)

```json
{
  "data": [
    {
      "ending_at": "2019-12-27T18:11:19.117Z",
      "results": [
        {
          "cache_creation": {
            "ephemeral_1h_input_tokens": 0,
            "ephemeral_5m_input_tokens": 0
          },
          "cache_read_input_tokens": 0,
          "claude_tag_category": "dm",
          "claude_tag_user_id": "U0123ABCDEF",
          "context_window": "0-200k",
          "inference_geo": "global",
          "model": "claude-opus-5-5",
          "output_tokens": 0,
          "product": "chat",
          "rbac_group_id": "rbac_group_012rppKaSVsmTo6NqRDXQXNF",
          "requests": 0,
          "server_tool_use": {
            "web_search_requests": 10
          },
          "slack_channel_id": "C0123ABCDEF",
          "speed": "fast",
          "uncached_input_tokens": 0
        }
      ],
      "starting_at": "2019-12-27T18:11:19.117Z"
    }
  ],
  "data_refreshed_at": "2019-12-27T18:11:19.117Z",
  "has_more": true,
  "next_page": "next_page",
  "organization_id": "org_013FP9SaFPBg7Kw7fetjn6cF"
}
```