---
title: Get Tunnel
url: https://platform.claude.com/docs/en/api/beta/tunnels/retrieve
---

# Get Tunnel

**GET** `/v1/tunnels/{tunnel_id}`

The Tunnels API is in research preview. It requires the `anthropic-beta: mcp-tunnels-2026-06-22` header and may change without a deprecation period. It supersedes the Admin API endpoints at `/v1/organizations/tunnels`, which remain available during a migration window.

Fetches a tunnel by ID.

## Path parameters

- `tunnel_id: string`

  ID of the tunnel (`tnl_...`).

## Headers

- `"anthropic-version": optional string`

  The version of the Claude API you want to use.

  Read more about versioning and our version history [here](https://platform.claude.com/docs/en/api/versioning?sdk=http).

- `"anthropic-beta": optional array of AnthropicBeta`

  This endpoint is in beta: requests must send `mcp-tunnels-2026-06-22` in this header.

  - `string`

  - `"computer-use-2024-10-22"`

  - `"computer-use-2025-01-24"`

  - `"output-128k-2025-02-19"`

  - `"mcp-client-2025-04-04"`

  - `"mcp-client-2025-11-20"`

  - `"dev-full-thinking-2025-05-14"`

  - `"interleaved-thinking-2025-05-14"`

  - `"code-execution-2025-05-22"`

  - `"context-1m-2025-08-07"`

  - `"context-management-2025-06-27"`

  - `"model-context-window-exceeded-2025-08-26"`

  - `"fast-mode-2026-02-01"`

  - `"output-300k-2026-03-24"`

  - `"user-profiles-2026-03-24"`

  - `"user-profiles-2026-08-18"`

  - `"user-profiles-2026-09-04"`

  - `"advisor-tool-2026-03-01"`

  - `"managed-agents-2026-04-01"`

  - `"dreaming-2026-04-21"`

  - `"thinking-token-count-2026-05-13"`

  - `"server-side-fallback-2026-06-01"`

  - `"server-side-fallback-2026-07-01"`

  - `"fallback-credit-2026-06-01"`

  - `"fallback-credit-2026-07-01"`

  - `"agent-memory-2026-07-22"`

  - `"mid-conversation-tool-changes-2026-07-01"`

  - `"compact-2026-01-12"`

  - `"computer-use-2025-11-24"`

  - `"mcp-tunnels-2026-06-22"`

  - `"structured-outputs-2025-11-13"`

  - `"task-budgets-2026-03-13"`

  - `"thinking-display-updates-2026-08-18"`

  - `"mid-conversation-output-config-2026-07-01"`

  - `"thinking-binding-controls-2026-08-01"`

  - `"mid-conversation-system-clear-at-2026-08-21"`

  - `"compact-2026-09-04"`

  - `"inline-tools-2026-09-15"`

  - `"mcp-client-2026-09-15"`

  - `"ce-plugins-2026-09-01"`

  - `"spend-limit-reads-2026-09-26"`

  - `"telemetry-destinations-2026-08-11"`

  - `"webhooks-2026-10-07"`

  - `"admin-user-sign-out-2026-10-08"`

  - `"message-threads-2026-08-12"`

  - `"analytics-usage-cost-2026-08-24"`

  - `"experimental-claude-tag-2026-10-21"`

  - `"admin-ip-allowlist-2026-10-22"`

  - `"ce-claude-code-managed-settings-2026-10-06"`

  - `"ce-connectors-2026-09-16"`

  - `"ce-project-tags-2026-10-09"`

  - `"efs-2026-10-01"`

  - `"google-managed-data-controls-2026-09-01"`

  - `"mcp-client-2026-11-21"`

  - `"platform-efs-attestation-2026-11-05"`

  - `"resumption-2026-10-08"`

  - `"thinking-display-titles-2026-12-01"`

  - `"user-profiles-billing-2026-10-01"`

- `"anthropic-workspace-id": optional string`

  Optional header to select the Workspace for this request. The value is a Workspace ID (for example, `wrkspc_011CZkZaBF1tNoB5wlCeusgy`).

  Only needed for credentials that can act on more than one Workspace. A credential that belongs to a specific Workspace may omit it; if sent, it must match that Workspace.

## Returns

- `BetaTunnel object`

  An MCP tunnel.

  - `type: "tunnel"`

  - `id: string`

    Unique identifier for the tunnel, prefixed with `tnl_`.

  - `archived_at: string or null`

    RFC 3339 datetime string indicating when the tunnel was archived. Null if it is not archived.

    format: date-time

  - `created_at: string`

    RFC 3339 datetime string indicating when the tunnel was created.

    format: date-time

  - `display_name: string or null`

    Human-readable name for the tunnel (1-255 characters). Null if unset or withheld.

  - `domain: string`

    Anthropic-assigned hostname for the tunnel. MCP server URLs whose host is a subdomain of this value are routed through the tunnel. Globally unique and never reused, even after the tunnel is archived.

## Example

```bash
curl https://api.anthropic.com/v1/tunnels/$TUNNEL_ID \
    -H 'anthropic-version: 2026-10-21' \
    -H 'anthropic-beta: mcp-tunnels-2026-06-22' \
    -H "Authorization: Bearer $ANTHROPIC_API_KEY"
```

### Response (200)

```json
{
  "id": "id",
  "archived_at": "2019-12-27T18:11:19.117Z",
  "created_at": "2019-12-27T18:11:19.117Z",
  "display_name": "display_name",
  "domain": "domain",
  "type": "tunnel"
}
```