---
title: Get Tunnel
url: https://platform.claude.com/docs/en/api/beta/organization/mcp_tunnels/retrieve
---

# Get Tunnel

**GET** `/v1/organizations/tunnels/{tunnel_id}`

**Deprecated**

**Deprecated.** This Admin API endpoint is superseded by `/v1/tunnels` on the Claude API and will be removed after a migration window. New integrations should use [`/v1/tunnels`](https://platform.claude.com/docs/en/api/beta/tunnels?sdk=http) with the `anthropic-beta: mcp-tunnels-2026-06-22` header and a WIF token carrying the `workspace:manage_tunnels` scope. Existing integrations continue to work with the `mcp-tunnels-2026-05-19` header and `org:manage_tunnels` scope during the migration window.

Retrieve a single tunnel in the caller's organization by ID.

## Path parameters

- `tunnel_id: string`

  ID of the Tunnel.

## Headers

- `"anthropic-version": optional string`

  The version of the Claude API you want to use.

  Read more about versioning and our version history [here](https://platform.claude.com/docs/en/api/versioning?sdk=http).

- `"anthropic-beta": array of AnthropicBeta`

  This endpoint is in beta: requests must send `mcp-tunnels-2026-05-19` in this header.

  - `string`

  - `"computer-use-2024-10-22"`

  - `"computer-use-2025-01-24"`

  - `"output-128k-2025-02-19"`

  - `"mcp-client-2025-04-04"`

  - `"mcp-client-2025-11-20"`

  - `"dev-full-thinking-2025-05-14"`

  - `"interleaved-thinking-2025-05-14"`

  - `"code-execution-2025-05-22"`

  - `"context-1m-2025-08-07"`

  - `"context-management-2025-06-27"`

  - `"model-context-window-exceeded-2025-08-26"`

  - `"fast-mode-2026-02-01"`

  - `"output-300k-2026-03-24"`

  - `"user-profiles-2026-03-24"`

  - `"user-profiles-2026-08-18"`

  - `"user-profiles-2026-09-04"`

  - `"advisor-tool-2026-03-01"`

  - `"managed-agents-2026-04-01"`

  - `"dreaming-2026-04-21"`

  - `"thinking-token-count-2026-05-13"`

  - `"server-side-fallback-2026-06-01"`

  - `"server-side-fallback-2026-07-01"`

  - `"fallback-credit-2026-06-01"`

  - `"fallback-credit-2026-07-01"`

  - `"agent-memory-2026-07-22"`

  - `"mid-conversation-tool-changes-2026-07-01"`

  - `"compact-2026-01-12"`

  - `"computer-use-2025-11-24"`

  - `"mcp-tunnels-2026-06-22"`

  - `"structured-outputs-2025-11-13"`

  - `"task-budgets-2026-03-13"`

  - `"thinking-display-updates-2026-08-18"`

  - `"mid-conversation-output-config-2026-07-01"`

  - `"thinking-binding-controls-2026-08-01"`

  - `"mid-conversation-system-clear-at-2026-08-21"`

  - `"compact-2026-09-04"`

  - `"inline-tools-2026-09-15"`

  - `"mcp-client-2026-09-15"`

  - `"ce-plugins-2026-09-01"`

  - `"spend-limit-reads-2026-09-26"`

  - `"telemetry-destinations-2026-08-11"`

  - `"webhooks-2026-10-07"`

  - `"admin-user-sign-out-2026-10-08"`

  - `"message-threads-2026-08-12"`

  - `"analytics-usage-cost-2026-08-24"`

  - `"experimental-claude-tag-2026-10-21"`

  - `"admin-ip-allowlist-2026-10-22"`

  - `"ce-claude-code-managed-settings-2026-10-06"`

  - `"ce-connectors-2026-09-16"`

  - `"ce-project-tags-2026-10-09"`

  - `"efs-2026-10-01"`

  - `"google-managed-data-controls-2026-09-01"`

  - `"mcp-client-2026-11-21"`

  - `"platform-efs-attestation-2026-11-05"`

  - `"resumption-2026-10-08"`

  - `"thinking-display-titles-2026-12-01"`

  - `"user-profiles-billing-2026-10-01"`

## Returns

- `BetaOrganizationTunnel object`

  - `type: "tunnel"`

    Object type. Always `tunnel` for Tunnels.

    default: tunnel

  - `id: string`

    ID of the Tunnel.

  - `archived_at: string or null`

    RFC 3339 datetime string indicating when the Tunnel was archived, or
    `null` if it is not archived.

    format: date-time

  - `created_at: string`

    RFC 3339 datetime string indicating when the Tunnel was created.

    format: date-time

  - `display_name: string or null`

    Human-readable name for the Tunnel (1–255 characters), or `null` if unset or
    withheld.

  - `domain: string`

    Anthropic-assigned hostname for the Tunnel. MCP server URLs whose host is a
    subdomain of this value are routed through the Tunnel. Globally unique and
    never reused, even after the Tunnel is archived.

  - `workspace_id: string or null`

    ID of the Workspace this Tunnel belongs to. May be `null` for a Tunnel in
    the default Workspace. A Tunnel never moves to another Workspace.

## Errors

Any method can also return the general [HTTP errors](https://platform.claude.com/docs/en/api/errors?sdk=http).

Each code below is the value of `error.details.error_code` in the response body.

- `sandbox_egress_restricted` (HTTP status 403)

  The request came from a Claude sandbox with restricted network access, which is not allowed to make this request. Send it from outside the sandbox, or from a sandbox with unrestricted network access.

## Example

```bash
curl https://api.anthropic.com/v1/organizations/tunnels/$TUNNEL_ID \
    -H 'anthropic-version: 2026-10-21' \
    -H 'anthropic-beta: mcp-tunnels-2026-05-19' \
    -H "Authorization: Bearer $ANTHROPIC_API_KEY"
```

### Response (200)

```json
{
  "id": "tnl_01Hx9Kp2RtQvMn3sWbYdLcF8",
  "archived_at": "2024-11-01T23:59:27.427722Z",
  "created_at": "2024-10-30T23:58:27.427722Z",
  "display_name": "Production",
  "domain": "a1b2c3d4.tunnel.anthropic.com",
  "type": "tunnel",
  "workspace_id": "wrkspc_01AbCdEfGhJkLmNpQrStUvWx"
}
```