---
title: Get Tunnel Certificate
url: https://platform.claude.com/docs/en/api/beta/tunnels/certificates/retrieve
---

# Get Tunnel Certificate

**GET** `/v1/tunnels/{tunnel_id}/certificates/{certificate_id}`

The Tunnels API is in research preview. It requires the `anthropic-beta: mcp-tunnels-2026-06-22` header and may change without a deprecation period. It supersedes the Admin API endpoints at `/v1/organizations/tunnels`, which remain available during a migration window.

Fetches a tunnel certificate by ID.

## Path parameters

- `tunnel_id: string`

  ID of the tunnel (`tnl_...`).

- `certificate_id: string`

  ID of the certificate (`tcrt_...`).

## Headers

- `"anthropic-version": optional string`

  The version of the Claude API you want to use.

  Read more about versioning and our version history [here](https://platform.claude.com/docs/en/api/versioning?sdk=http).

- `"anthropic-beta": optional array of AnthropicBeta`

  This endpoint is in beta: requests must send `mcp-tunnels-2026-06-22` in this header.

  - `string`

  - `"computer-use-2024-10-22"`

  - `"computer-use-2025-01-24"`

  - `"output-128k-2025-02-19"`

  - `"mcp-client-2025-04-04"`

  - `"mcp-client-2025-11-20"`

  - `"dev-full-thinking-2025-05-14"`

  - `"interleaved-thinking-2025-05-14"`

  - `"code-execution-2025-05-22"`

  - `"context-1m-2025-08-07"`

  - `"context-management-2025-06-27"`

  - `"model-context-window-exceeded-2025-08-26"`

  - `"fast-mode-2026-02-01"`

  - `"output-300k-2026-03-24"`

  - `"user-profiles-2026-03-24"`

  - `"user-profiles-2026-08-18"`

  - `"user-profiles-2026-09-04"`

  - `"advisor-tool-2026-03-01"`

  - `"managed-agents-2026-04-01"`

  - `"dreaming-2026-04-21"`

  - `"thinking-token-count-2026-05-13"`

  - `"server-side-fallback-2026-06-01"`

  - `"server-side-fallback-2026-07-01"`

  - `"fallback-credit-2026-06-01"`

  - `"fallback-credit-2026-07-01"`

  - `"agent-memory-2026-07-22"`

  - `"mid-conversation-tool-changes-2026-07-01"`

  - `"compact-2026-01-12"`

  - `"computer-use-2025-11-24"`

  - `"mcp-tunnels-2026-06-22"`

  - `"structured-outputs-2025-11-13"`

  - `"task-budgets-2026-03-13"`

  - `"thinking-display-updates-2026-08-18"`

  - `"mid-conversation-output-config-2026-07-01"`

  - `"thinking-binding-controls-2026-08-01"`

  - `"mid-conversation-system-clear-at-2026-08-21"`

  - `"compact-2026-09-04"`

  - `"inline-tools-2026-09-15"`

  - `"mcp-client-2026-09-15"`

  - `"ce-plugins-2026-09-01"`

  - `"spend-limit-reads-2026-09-26"`

  - `"telemetry-destinations-2026-08-11"`

  - `"webhooks-2026-10-07"`

  - `"admin-user-sign-out-2026-10-08"`

  - `"message-threads-2026-08-12"`

  - `"analytics-usage-cost-2026-08-24"`

  - `"experimental-claude-tag-2026-10-21"`

  - `"admin-ip-allowlist-2026-10-22"`

  - `"ce-claude-code-managed-settings-2026-10-06"`

  - `"ce-connectors-2026-09-16"`

  - `"ce-project-tags-2026-10-09"`

  - `"efs-2026-10-01"`

  - `"google-managed-data-controls-2026-09-01"`

  - `"mcp-client-2026-11-21"`

  - `"platform-efs-attestation-2026-11-05"`

  - `"resumption-2026-10-08"`

  - `"thinking-display-titles-2026-12-01"`

  - `"user-profiles-billing-2026-10-01"`

- `"anthropic-workspace-id": optional string`

  Optional header to select the Workspace for this request. The value is a Workspace ID (for example, `wrkspc_011CZkZaBF1tNoB5wlCeusgy`).

  Only needed for credentials that can act on more than one Workspace. A credential that belongs to a specific Workspace may omit it; if sent, it must match that Workspace.

## Returns

- `BetaTunnelCertificate object`

  A CA certificate attached to a tunnel.

  - `type: "tunnel_certificate"`

  - `id: string`

    Unique identifier for the certificate, prefixed with `tcrt_`.

  - `archived_at: string or null`

    RFC 3339 datetime string indicating when the certificate was archived. Null if it is still in the trusted set.

    format: date-time

  - `created_at: string`

    RFC 3339 datetime string indicating when the certificate was registered.

    format: date-time

  - `expires_at: string or null`

    RFC 3339 datetime string indicating when the certificate expires, or `null` if it does not expire.

    format: date-time

  - `fingerprint: string`

    Lowercase hex SHA-256 fingerprint of the certificate's DER encoding.

  - `tunnel_id: string`

    ID of the tunnel the certificate is registered against.

## Example

```bash
curl https://api.anthropic.com/v1/tunnels/$TUNNEL_ID/certificates/$CERTIFICATE_ID \
    -H 'anthropic-version: 2026-10-21' \
    -H 'anthropic-beta: mcp-tunnels-2026-06-22' \
    -H "Authorization: Bearer $ANTHROPIC_API_KEY"
```

### Response (200)

```json
{
  "id": "id",
  "archived_at": "2019-12-27T18:11:19.117Z",
  "created_at": "2019-12-27T18:11:19.117Z",
  "expires_at": "2019-12-27T18:11:19.117Z",
  "fingerprint": "fingerprint",
  "tunnel_id": "tunnel_id",
  "type": "tunnel_certificate"
}
```