---
title: Get Tunnel Certificate
url: https://platform.claude.com/docs/en/api/beta/organization/mcp_tunnels/tunnel_certificates/retrieve
---

# Get Tunnel Certificate

**GET** `/v1/organizations/tunnels/{tunnel_id}/certificates/{certificate_id}`

**Deprecated**

**Deprecated.** This Admin API endpoint is superseded by `/v1/tunnels` on the Claude API and will be removed after a migration window. New integrations should use [`/v1/tunnels`](https://platform.claude.com/docs/en/api/beta/tunnels?sdk=http) with the `anthropic-beta: mcp-tunnels-2026-06-22` header and a WIF token carrying the `workspace:manage_tunnels` scope. Existing integrations continue to work with the `mcp-tunnels-2026-05-19` header and `org:manage_tunnels` scope during the migration window.

Retrieve a single certificate registered on a tunnel by ID.

## Path parameters

- `tunnel_id: string`

  ID of the Tunnel.

- `certificate_id: string`

  ID of the Tunnel Certificate.

## Headers

- `"anthropic-version": optional string`

  The version of the Claude API you want to use.

  Read more about versioning and our version history [here](https://platform.claude.com/docs/en/api/versioning?sdk=http).

- `"anthropic-beta": array of AnthropicBeta`

  This endpoint is in beta: requests must send `mcp-tunnels-2026-05-19` in this header.

  - `string`

  - `"computer-use-2024-10-22"`

  - `"computer-use-2025-01-24"`

  - `"output-128k-2025-02-19"`

  - `"mcp-client-2025-04-04"`

  - `"mcp-client-2025-11-20"`

  - `"dev-full-thinking-2025-05-14"`

  - `"interleaved-thinking-2025-05-14"`

  - `"code-execution-2025-05-22"`

  - `"context-1m-2025-08-07"`

  - `"context-management-2025-06-27"`

  - `"model-context-window-exceeded-2025-08-26"`

  - `"fast-mode-2026-02-01"`

  - `"output-300k-2026-03-24"`

  - `"user-profiles-2026-03-24"`

  - `"user-profiles-2026-08-18"`

  - `"user-profiles-2026-09-04"`

  - `"advisor-tool-2026-03-01"`

  - `"managed-agents-2026-04-01"`

  - `"dreaming-2026-04-21"`

  - `"thinking-token-count-2026-05-13"`

  - `"server-side-fallback-2026-06-01"`

  - `"server-side-fallback-2026-07-01"`

  - `"fallback-credit-2026-06-01"`

  - `"fallback-credit-2026-07-01"`

  - `"agent-memory-2026-07-22"`

  - `"mid-conversation-tool-changes-2026-07-01"`

  - `"compact-2026-01-12"`

  - `"computer-use-2025-11-24"`

  - `"mcp-tunnels-2026-06-22"`

  - `"structured-outputs-2025-11-13"`

  - `"task-budgets-2026-03-13"`

  - `"thinking-display-updates-2026-08-18"`

  - `"mid-conversation-output-config-2026-07-01"`

  - `"thinking-binding-controls-2026-08-01"`

  - `"mid-conversation-system-clear-at-2026-08-21"`

  - `"compact-2026-09-04"`

  - `"inline-tools-2026-09-15"`

  - `"mcp-client-2026-09-15"`

  - `"ce-plugins-2026-09-01"`

  - `"spend-limit-reads-2026-09-26"`

  - `"telemetry-destinations-2026-08-11"`

  - `"webhooks-2026-10-07"`

  - `"admin-user-sign-out-2026-10-08"`

  - `"message-threads-2026-08-12"`

  - `"analytics-usage-cost-2026-08-24"`

  - `"experimental-claude-tag-2026-10-21"`

  - `"admin-ip-allowlist-2026-10-22"`

  - `"ce-claude-code-managed-settings-2026-10-06"`

  - `"ce-connectors-2026-09-16"`

  - `"ce-project-tags-2026-10-09"`

  - `"efs-2026-10-01"`

  - `"google-managed-data-controls-2026-09-01"`

  - `"mcp-client-2026-11-21"`

  - `"platform-efs-attestation-2026-11-05"`

  - `"resumption-2026-10-08"`

  - `"thinking-display-titles-2026-12-01"`

  - `"user-profiles-billing-2026-10-01"`

## Returns

- `BetaOrganizationTunnelCertificate object`

  - `type: "tunnel_certificate"`

    Object type. Always `tunnel_certificate` for Tunnel Certificates.

    default: tunnel_certificate

  - `id: string`

    ID of the Tunnel Certificate.

  - `archived_at: string or null`

    RFC 3339 datetime string indicating when the certificate was archived, or
    `null` if it is not archived.

    format: date-time

  - `created_at: string`

    RFC 3339 datetime string indicating when the certificate was registered.

    format: date-time

  - `expires_at: string or null`

    RFC 3339 datetime string indicating when the certificate expires, or
    `null` if it does not expire.

    format: date-time

  - `fingerprint: string`

    The certificate's SHA-256 fingerprint, as a lowercase hex string.

  - `tunnel_id: string`

    ID of the Tunnel this certificate is registered against.

## Errors

Any method can also return the general [HTTP errors](https://platform.claude.com/docs/en/api/errors?sdk=http).

Each code below is the value of `error.details.error_code` in the response body.

- `sandbox_egress_restricted` (HTTP status 403)

  The request came from a Claude sandbox with restricted network access, which is not allowed to make this request. Send it from outside the sandbox, or from a sandbox with unrestricted network access.

## Example

```bash
curl https://api.anthropic.com/v1/organizations/tunnels/$TUNNEL_ID/certificates/$CERTIFICATE_ID \
    -H 'anthropic-version: 2026-10-21' \
    -H 'anthropic-beta: mcp-tunnels-2026-05-19' \
    -H "Authorization: Bearer $ANTHROPIC_API_KEY"
```

### Response (200)

```json
{
  "id": "tcrt_01JmWq4ZxnBvR7tKpY2sLdH9",
  "archived_at": "2024-11-01T23:59:27.427722Z",
  "created_at": "2024-10-30T23:58:27.427722Z",
  "expires_at": "2024-10-30T23:58:27.427722Z",
  "fingerprint": "9f86d081884c7d659a2feaa0c55ad015a3bf4f1b2b0b822cd15d6c15b0f00a08",
  "tunnel_id": "tnl_01Hx9Kp2RtQvMn3sWbYdLcF8",
  "type": "tunnel_certificate"
}
```