---
title: Get User
url: https://platform.claude.com/docs/en/api/beta/organization/users/retrieve
---

# Get User

**GET** `/v1/organizations/users/{user_id}`

Retrieve a member of the organization by user ID.

## Path parameters

- `user_id: string`

  ID of the User.

## Headers

- `"anthropic-version": optional string`

  The version of the Claude API you want to use.

  Read more about versioning and our version history [here](https://platform.claude.com/docs/en/api/versioning?sdk=http).

## Returns

- `BetaOrganizationUser object`

  - `type: "user"`

    Object type.

    For Users, this is always `"user"`.

    default: user

  - `id: string`

    ID of the User.

  - `added_at: string`

    RFC 3339 datetime string indicating when the User joined the Organization.

    format: date-time

  - `email: string`

    Email of the User.

  - `name: string`

    Name of the User.

  - `role: BetaOrganizationRole`

    Organization role of the User.

    - `"admin"`

    - `"billing"`

    - `"claude_code_user"`

    - `"developer"`

    - `"managed"`

    - `"membership_admin"`

    - `"owner"`

    - `"primary_owner"`

    - `"user"`

## Example

```bash
curl https://api.anthropic.com/v1/organizations/users/$USER_ID \
    -H 'anthropic-version: 2026-10-21' \
    -H "Authorization: Bearer $ANTHROPIC_API_KEY"
```

### Response (200)

```json
{
  "id": "user_01WxYzAbCdEfGhJkMnPqRsTu",
  "added_at": "2024-10-30T23:58:27.427722Z",
  "email": "user@example.com",
  "name": "Jane Doe",
  "role": "admin",
  "type": "user"
}
```