---
title: Get User Profile
url: https://platform.claude.com/docs/en/api/beta/user_profiles/retrieve
---

# Get User Profile

**GET** `/v1/user_profiles/{user_profile_id}`

Get a user profile by ID to check the details stored for it.

See the [User profiles guide](https://platform.claude.com/docs/en/manage-claude/user-profiles?sdk=http) for how to set up and manage profiles.

## Path parameters

- `user_profile_id: string`

  The ID of the user profile to get (`uprof_...`).

## Headers

- `"anthropic-version": optional string`

  The version of the Claude API you want to use.

  Read more about versioning and our version history [here](https://platform.claude.com/docs/en/api/versioning?sdk=http).

- `"anthropic-beta": optional array of AnthropicBeta`

  Optional header to specify the beta version(s) you want to use.

  - `string`

  - `"computer-use-2024-10-22"`

  - `"computer-use-2025-01-24"`

  - `"output-128k-2025-02-19"`

  - `"mcp-client-2025-04-04"`

  - `"mcp-client-2025-11-20"`

  - `"dev-full-thinking-2025-05-14"`

  - `"interleaved-thinking-2025-05-14"`

  - `"code-execution-2025-05-22"`

  - `"context-1m-2025-08-07"`

  - `"context-management-2025-06-27"`

  - `"model-context-window-exceeded-2025-08-26"`

  - `"fast-mode-2026-02-01"`

  - `"output-300k-2026-03-24"`

  - `"user-profiles-2026-03-24"`

  - `"user-profiles-2026-08-18"`

  - `"user-profiles-2026-09-04"`

  - `"advisor-tool-2026-03-01"`

  - `"managed-agents-2026-04-01"`

  - `"dreaming-2026-04-21"`

  - `"thinking-token-count-2026-05-13"`

  - `"server-side-fallback-2026-06-01"`

  - `"server-side-fallback-2026-07-01"`

  - `"fallback-credit-2026-06-01"`

  - `"fallback-credit-2026-07-01"`

  - `"agent-memory-2026-07-22"`

  - `"mid-conversation-tool-changes-2026-07-01"`

  - `"compact-2026-01-12"`

  - `"computer-use-2025-11-24"`

  - `"mcp-tunnels-2026-06-22"`

  - `"structured-outputs-2025-11-13"`

  - `"task-budgets-2026-03-13"`

  - `"thinking-display-updates-2026-08-18"`

  - `"mid-conversation-output-config-2026-07-01"`

  - `"thinking-binding-controls-2026-08-01"`

  - `"mid-conversation-system-clear-at-2026-08-21"`

  - `"compact-2026-09-04"`

  - `"inline-tools-2026-09-15"`

  - `"mcp-client-2026-09-15"`

  - `"ce-plugins-2026-09-01"`

  - `"spend-limit-reads-2026-09-26"`

  - `"telemetry-destinations-2026-08-11"`

  - `"webhooks-2026-10-07"`

  - `"admin-user-sign-out-2026-10-08"`

  - `"message-threads-2026-08-12"`

  - `"analytics-usage-cost-2026-08-24"`

  - `"experimental-claude-tag-2026-10-21"`

  - `"admin-ip-allowlist-2026-10-22"`

  - `"ce-claude-code-managed-settings-2026-10-06"`

  - `"ce-connectors-2026-09-16"`

  - `"ce-project-tags-2026-10-09"`

  - `"efs-2026-10-01"`

  - `"google-managed-data-controls-2026-09-01"`

  - `"mcp-client-2026-11-21"`

  - `"platform-efs-attestation-2026-11-05"`

  - `"resumption-2026-10-08"`

  - `"thinking-display-titles-2026-12-01"`

  - `"user-profiles-billing-2026-10-01"`

- `"anthropic-workspace-id": optional string`

  Optional header to select the Workspace for this request. The value is a Workspace ID (for example, `wrkspc_011CZkZaBF1tNoB5wlCeusgy`).

  Only needed for credentials that can act on more than one Workspace. A credential that belongs to a specific Workspace may omit it; if sent, it must match that Workspace.

## Returns

- `BetaUserProfile object`

  A record of an entity that the platform serves through the API, such as an end-user of the platform's product or a company that the platform resells Claude access to.

  A Messages, Message Batches or token counting request can send a profile's `id` in the `anthropic-user-profile-id` header to attribute the request to that entity.

  - `type: "user_profile"`

    Object type. Always `user_profile`.

  - `id: string`

    Unique identifier for this user profile, prefixed `uprof_`.

  - `access_type: "application" or "passthrough"`

    How the platform uses the API for this entity: `application` (default) or `passthrough`. Absent under the legacy `user-profiles-2026-03-24` beta header.

    - `"application"`

      The user profile represents an individual end-user of a product that the platform builds on the API. New profiles get this value by default.

    - `"passthrough"`

      The user profile represents a company that the platform resells Claude access to.

  - `created_at: string`

    When this user profile was created, in RFC 3339 format.

    format: date-time

  - `enforcement_actions: array of BetaUserProfileEnforcementAction`

    The enforcement actions open on this profile; empty when none is open. Absent under the `user-profiles-2026-09-04` and earlier beta headers.

    - `BetaUserProfileEnforcementActionRestriction object`

      Anthropic has limited how it serves the end user until the action is resolved. The end user may still be served in part.

      - `type: "restriction"`

      - `id: string`

        The action's ID (`enac_...`), stable while the action is open.

      - `action: BetaUserProfileEnforcementActionNextStep or null`

        The next step on the action: `verify` or `null`. `verify`: the end user can clear it now by passing an identity check. `null`: there is nothing the end user can do now to clear it, including while Anthropic reviews an identity check the end user submitted.

      - `expires_at: string or null`

        When the action ends on its own, in RFC 3339 format; it stops showing once this time has passed. `null` when it has no end date, and always `null` when `reason` is `account_compromise`.

        format: date-time

      - `opened_at: string`

        When Anthropic opened the action, in RFC 3339 format.

        format: date-time

      - `reason: BetaUserProfileEnforcementActionReason`

        Why Anthropic placed the limit: `unsupported_region`, `fraud_or_abuse`, `high_harm`, `usage_policy_violation`, `account_compromise` or `unspecified`.

        - `"unsupported_region"`

        - `"fraud_or_abuse"`

        - `"high_harm"`

        - `"usage_policy_violation"`

        - `"account_compromise"`

        - `"unspecified"`

    - `BetaUserProfileEnforcementActionBan object`

      Anthropic has stopped serving the end user where the ban applies and does not plan to serve them there again.

      - `type: "ban"`

      - `id: string`

        The action's ID (`enac_...`), stable while the action is open.

      - `action: BetaUserProfileEnforcementActionNextStep or null`

        Always `null`: the end user cannot clear a ban.

      - `expires_at: string or null`

        Always `null`: a ban has no end date.

        format: date-time

      - `opened_at: string`

        When Anthropic opened the action, in RFC 3339 format.

        format: date-time

      - `reason: BetaUserProfileEnforcementActionReason`

        Why Anthropic placed the limit: `unsupported_region`, `fraud_or_abuse`, `high_harm`, `usage_policy_violation`, `account_compromise` or `unspecified`.

  - `enforcement_status: BetaUserProfileEnforcementStatus`

    Anthropic's enforcement status of this profile, from its open enforcement actions and any identity check under review, by the first rule that applies: `banned` while any open action is a `ban`; `pending` while a restriction that an identity check can clear is open, the end user has submitted that check, Anthropic's review of it has not ended, and no open action's `reason` is `account_compromise`; `restricted` while any action is open; `unrestricted` while none is. Absent under the `user-profiles-2026-09-04` and earlier beta headers.

    - `"unrestricted"`

    - `"pending"`

    - `"restricted"`

    - `"banned"`

  - `external_user_details: BetaUserProfileExternalUserDetails`

    Details about the entity this profile represents, as the platform states them; not verified by Anthropic. Every field is present, `null` until the platform supplies a value. Absent under the legacy `user-profiles-2026-03-24` and `user-profiles-2026-08-18` beta headers, which serve `reference_id` as the top-level `external_id` and, under `user-profiles-2026-08-18`, `onboarded_at` as `external_user_onboarded_at`.

    - `account_status: "active" or "suspended" or "blocked" or null`

      The status of the entity's account on the platform: `active`, `suspended` or `blocked`. `null` until the platform supplies one.

      - `"active"`

        The platform has neither restricted nor barred the account of the entity that the user profile represents.

      - `"suspended"`

        The platform has restricted the account of the entity that the user profile represents and may restore it.

      - `"blocked"`

        The platform has barred the account of the entity that the user profile represents.

    - `country: string or null`

      The country the platform associates with the entity, as an ISO 3166-1 alpha-2 code. `null` until the platform supplies one.

    - `email_hash: string or null`

      The platform-computed hash of the entity's email address. `null` until the platform supplies one.

    - `entity_type: "individual" or "business" or "non_profit" or "government" or null`

      What kind of entity the profile represents: `individual`, `business`, `non_profit` or `government`. `null` until the platform supplies one.

      - `"individual"`

      - `"business"`

      - `"non_profit"`

      - `"government"`

    - `name_hash: string or null`

      The platform-computed hash of the entity's name. `null` until the platform supplies one.

    - `onboarded_at: string or null`

      When the entity opened its account with the platform, as stated by the platform, in RFC 3339 format (UTC). `null` until the platform supplies one.

      format: date-time

    - `reference_id: string or null`

      The platform's own reference for the entity. `null` until the platform supplies one.

  - `metadata: map[string]`

    Arbitrary key-value metadata. Maximum 16 pairs, keys up to 64 chars, values up to 512 chars.

  - `name: string or null`

    Real-world name of the entity this profile represents (company or individual). For a company the platform resells Claude access to (`access_type` `passthrough`) this is that company's name. `null` until the platform supplies one.

  - `policy_attestations: map[BetaUserProfilePolicyAttestation]`

    Policy attestations recorded on this profile, keyed by attestation key (for example `efs_edc_20261119`). Each value says how the platform established the attestation. Send the `platform-efs-attestation-2026-11-05` beta header to read these; without that header this can be `{}` whatever the profile holds.

    - `BetaUserProfilePolicyAttestationListMatch object`

      The platform found the end customer in a version of the attestation key's eligibility list.

      - `type: "list"`

      - `eligibility_list_id: string`

        ID of the version of the attestation key's eligibility list in which the platform found the end customer, prefixed `elst_`.

    - `BetaUserProfilePolicyAttestationDefinition object`

      The platform itself applied the definition in the attestation key's policy. Only platforms that Anthropic has approved to apply the definition themselves may use this type. Others use `list`.

      - `type: "policy"`

    - `BetaUserProfilePolicyAttestationUnspecified object`

      The attestation was recorded without saying how it was established.

      - `type: "unspecified"`

  - `programs: BetaUserProfilePrograms`

    The profile's standing in each Anthropic program, such as the Cyber Verification Program. Present when the request sends no user-profiles beta header; absent under the `user-profiles-2026-09-04` and earlier beta headers, which serve `trust_grants` instead.

    - `cyber: BetaUserProfileCyberProgram or null`

      The profile's standing in the Cyber Verification Program. `null` when the profile has no status in it. Only retrieving the profile gives the full answer: a list or update response can show `null`, or a status other than `active`, for a profile that reads `active` when retrieved.

      - `requirements: BetaUserProfileCyberRequirements or null`

        What a request that names the profile must allow to get the relaxed safeguards of every `active` tier. `null` when no tier is `active`, and wherever `tiers` is `{}`.

        - `data_retention: boolean`

          Whether Anthropic must be able to retain the request's inference data.

        - `human_review: boolean`

          Whether Anthropic personnel must be allowed to review the data retained from the request.

      - `status: BetaUserProfileProgramStatus`

        `active` when at least one tier is `active`, or when the profile has the program's access to earlier models. That access is not a tier: a profile that has it alone reads `active` with every tier `inactive`, or with `tiers` `{}` on a response that does not report tiers. When nothing is `active`, `pending` means that an application or enrollment is under review, or that what Anthropic approved does not yet apply to this profile, and `rejected` means that the application or enrollment was declined.

        - `"active"`

          The profile is in the program.

        - `"pending"`

          The profile is not in the program yet, and something is still awaited.

        - `"rejected"`

          The profile is not in the program and nothing is awaited: Anthropic has declined, or has withdrawn an earlier approval.

      - `tiers: map[BetaUserProfileCyberTier]`

        The program's tiers, keyed by tier: `a` (Specialized Access), `b` (Red Team Access) and `c` (Defense Access). A response reports either every tier or none. When it reports them, as retrieving the profile normally does, every tier has a key, whether or not it applies to the profile. When it does not, as in the list of user profiles, `tiers` is `{}`, which does not mean that the tiers are inactive. No tier implies another, so read the tier you need. Anthropic may add tiers; ignore a key you do not recognize.

        - `status: "active" or "inactive"`

          `active` when the tier applies to the profile, otherwise `inactive`. The response does not say why a tier is `inactive`: it can be in review, declined, withdrawn, never applied for, or approved but not applied to this profile.

          - `"active"`

          - `"inactive"`

    - `efs: BetaUserProfileEfsProgram or null`

      The profile's standing in Enterprise Frontier Safeguards. `null` unless the platform's attestation for the program is in place on this profile, or the entity it represents has applied to the program. A list of user profiles does not report this program: there it reads `null` for every profile, so retrieve the profile to read it.

      - `features: map[BetaUserProfileEfsFeature]`

        The program's features, keyed by feature: `data_retention_exemption` (use of models that normally require data retention, without the data being retained), `cmek` (customer-managed encryption keys) and `storage` (customer-owned storage). Every feature that the caller's organization may read has a key, whether or not it is approved; a missing key does not mean that the feature is inactive. Anthropic may add features; ignore a key you do not recognize.

        - `status: "active" or "inactive"`

          `active` when Anthropic has approved the entity the profile represents to use the feature, otherwise `inactive`. `active` does not mean that the feature is set up or switched on, which is a separate step.

          - `"active"`

          - `"inactive"`

      - `status: BetaUserProfileProgramStatus`

        Anthropic's decision on the entity the profile represents: `pending` while it is awaited, `active` once Anthropic has approved the entity for the program, or `rejected` once Anthropic has declined or has removed the entity from the program. `active` does not mean that any one feature is approved: read the feature you need in `features`.

  - `updated_at: string`

    When this user profile was last modified, in RFC 3339 format. It normally also updates shortly after Anthropic gives the profile an approval or withdraws one. Other changes to the statuses that Anthropic reports do not always update it, so read the status itself rather than watching this timestamp.

    format: date-time

## Example

```bash
curl https://api.anthropic.com/v1/user_profiles/$USER_PROFILE_ID \
    -H 'anthropic-version: 2026-10-21' \
    -H "Authorization: Bearer $ANTHROPIC_API_KEY"
```

### Response (200)

```json
{
  "id": "uprof_011CZkZCu8hGbp5mYRQgUmz9",
  "access_type": "application",
  "created_at": "2026-03-15T10:00:00Z",
  "enforcement_actions": [],
  "enforcement_status": "unrestricted",
  "external_user_details": {
    "account_status": "active",
    "country": "US",
    "email_hash": null,
    "entity_type": "business",
    "name_hash": null,
    "onboarded_at": "2024-11-02T08:15:00Z",
    "reference_id": "user_12345"
  },
  "metadata": {},
  "name": "Example User",
  "policy_attestations": {},
  "programs": {
    "cyber": {
      "requirements": null,
      "status": "active",
      "tiers": {
        "a": {
          "status": "inactive"
        },
        "b": {
          "status": "inactive"
        },
        "c": {
          "status": "inactive"
        }
      }
    },
    "efs": null
  },
  "type": "user_profile",
  "updated_at": "2026-03-15T10:00:00Z"
}
```

## Example (Claude Platform on AWS)

```bash
curl https://aws-external-anthropic.$AWS_REGION.api.aws/v1/user_profiles/$USER_PROFILE_ID \
    -H 'anthropic-version: 2026-10-21' \
    --aws-sigv4 "aws:amz:$AWS_REGION:aws-external-anthropic" \
    --user "$AWS_ACCESS_KEY_ID:$AWS_SECRET_ACCESS_KEY" \
    -H "x-amz-security-token: $AWS_SESSION_TOKEN" \
    -H "anthropic-workspace-id: $ANTHROPIC_AWS_WORKSPACE_ID"
```

## Example (Google Cloud, Anthropic managed)

```bash
curl https://claude.googleapis.com/v1/projects/$ANTHROPIC_GOOGLE_CLOUD_PROJECT/locations/global/claudeOrganization/invoke/v1/user_profiles/$USER_PROFILE_ID \
    -H 'anthropic-version: 2026-10-21' \
    -H "Authorization: Bearer $(gcloud auth application-default print-access-token)"
```