---
title: Get Work Item
url: https://platform.claude.com/docs/en/api/beta/environments/work/retrieve
---

# Get Work Item

**GET** `/v1/environments/{environment_id}/work/{work_id}`

Retrieve detailed information about a specific work item.

This endpoint accepts a Claude API key. It rejects the environment key and the work item's `secret`. On [Claude Platform on AWS](https://platform.claude.com/docs/en/build-with-claude/claude-platform-on-aws?sdk=http) or [Claude Models on Google Cloud (Anthropic managed)](https://platform.claude.com/docs/en/build-with-claude/claude-models-on-google-cloud/anthropic-managed?sdk=http), use that platform's credentials instead.

## Path parameters

- `environment_id: string`

- `work_id: string`

## Headers

- `"anthropic-version": optional string`

  The version of the Claude API you want to use.

  Read more about versioning and our version history [here](https://platform.claude.com/docs/en/api/versioning?sdk=http).

- `"anthropic-beta": optional array of AnthropicBeta`

  Optional header to specify the beta version(s) you want to use.

  - `string`

  - `"computer-use-2024-10-22"`

  - `"computer-use-2025-01-24"`

  - `"output-128k-2025-02-19"`

  - `"mcp-client-2025-04-04"`

  - `"mcp-client-2025-11-20"`

  - `"dev-full-thinking-2025-05-14"`

  - `"interleaved-thinking-2025-05-14"`

  - `"code-execution-2025-05-22"`

  - `"context-1m-2025-08-07"`

  - `"context-management-2025-06-27"`

  - `"model-context-window-exceeded-2025-08-26"`

  - `"fast-mode-2026-02-01"`

  - `"output-300k-2026-03-24"`

  - `"user-profiles-2026-03-24"`

  - `"user-profiles-2026-08-18"`

  - `"user-profiles-2026-09-04"`

  - `"advisor-tool-2026-03-01"`

  - `"managed-agents-2026-04-01"`

  - `"dreaming-2026-04-21"`

  - `"thinking-token-count-2026-05-13"`

  - `"server-side-fallback-2026-06-01"`

  - `"server-side-fallback-2026-07-01"`

  - `"fallback-credit-2026-06-01"`

  - `"fallback-credit-2026-07-01"`

  - `"agent-memory-2026-07-22"`

  - `"mid-conversation-tool-changes-2026-07-01"`

  - `"compact-2026-01-12"`

  - `"computer-use-2025-11-24"`

  - `"mcp-tunnels-2026-06-22"`

  - `"structured-outputs-2025-11-13"`

  - `"task-budgets-2026-03-13"`

  - `"thinking-display-updates-2026-08-18"`

  - `"mid-conversation-output-config-2026-07-01"`

  - `"thinking-binding-controls-2026-08-01"`

  - `"mid-conversation-system-clear-at-2026-08-21"`

  - `"compact-2026-09-04"`

  - `"inline-tools-2026-09-15"`

  - `"mcp-client-2026-09-15"`

  - `"ce-plugins-2026-09-01"`

  - `"spend-limit-reads-2026-09-26"`

  - `"telemetry-destinations-2026-08-11"`

  - `"webhooks-2026-10-07"`

  - `"admin-user-sign-out-2026-10-08"`

  - `"message-threads-2026-08-12"`

  - `"analytics-usage-cost-2026-08-24"`

  - `"experimental-claude-tag-2026-10-21"`

  - `"admin-ip-allowlist-2026-10-22"`

  - `"ce-claude-code-managed-settings-2026-10-06"`

  - `"ce-connectors-2026-09-16"`

  - `"ce-project-tags-2026-10-09"`

  - `"efs-2026-10-01"`

  - `"google-managed-data-controls-2026-09-01"`

  - `"mcp-client-2026-11-21"`

  - `"platform-efs-attestation-2026-11-05"`

  - `"resumption-2026-10-08"`

  - `"thinking-display-titles-2026-12-01"`

  - `"user-profiles-billing-2026-10-01"`

- `"anthropic-workspace-id": optional string`

  Optional header to select the Workspace for this request. The value is a Workspace ID (for example, `wrkspc_011CZkZaBF1tNoB5wlCeusgy`).

  Only needed for credentials that can act on more than one Workspace. A credential that belongs to a specific Workspace may omit it; if sent, it must match that Workspace.

## Returns

- `BetaSelfHostedWork object`

  Work resource representing a unit of work in a self-hosted environment.

  Work items are queued when sessions are created or when long-dormant sessions
  receive new messages. The environment worker polls for work to execute in a
  self-hosted sandbox.

  - `type: "work"`

    The type of object (always 'work')

    default: work

  - `id: string`

    Work identifier (e.g., 'work_...')

  - `acknowledged_at: string or null`

    RFC 3339 timestamp when the work item was acknowledged and assigned to a self-hosted sandbox

  - `created_at: string`

    RFC 3339 timestamp when work was created

  - `data: BetaSessionWorkData`

    The actual work to be performed

    - `type: "session"`

      Type of work data

    - `id: string`

      Session identifier (e.g., 'session_...')

  - `environment_id: string`

    Environment identifier this work belongs to (e.g., `env_...`)

  - `latest_heartbeat_at: string or null`

    RFC 3339 timestamp of the most recent heartbeat

  - `metadata: map[string]`

    User-provided metadata key-value pairs associated with this work item

  - `secret: string or null`

    Credential payload used by the environment worker to execute this work item. May be populated when polling for work; null on all other retrieval paths.

  - `started_at: string or null`

    RFC 3339 timestamp when work execution started

  - `state: "queued" or "starting" or "active" or 2 more`

    Current state of the work item

    - `"queued"`

    - `"starting"`

    - `"active"`

    - `"stopping"`

    - `"stopped"`

  - `stop_requested_at: string or null`

    RFC 3339 timestamp when stop was requested

  - `stopped_at: string or null`

    RFC 3339 timestamp when work execution stopped

## Errors

Any method can also return the general [HTTP errors](https://platform.claude.com/docs/en/api/errors?sdk=http).

Each code below is the value of `error.details.error_code` in the response body.

- `claude_code_key_creator_not_member` (HTTP status 400)

  The API key belongs to the Claude Code workspace, and the user who created it is no longer a member of the organization or of that workspace.

- `organization_on_hold` (HTTP status 400)

  Anthropic has disabled the organization for trust and safety reasons. An organization disabled for any other reason, such as billing, does not get this code. `appeal_url`, when present, is where the organization can appeal.

## Example

```bash
curl https://api.anthropic.com/v1/environments/$ENVIRONMENT_ID/work/$WORK_ID \
    -H 'anthropic-version: 2026-10-21' \
    -H 'anthropic-beta: managed-agents-2026-04-01' \
    -H "Authorization: Bearer $ANTHROPIC_API_KEY"
```

### Response (200)

```json
{
  "id": "id",
  "acknowledged_at": "acknowledged_at",
  "created_at": "created_at",
  "data": {
    "id": "id",
    "type": "session"
  },
  "environment_id": "environment_id",
  "latest_heartbeat_at": "latest_heartbeat_at",
  "metadata": {
    "foo": "string"
  },
  "secret": "secret",
  "started_at": "started_at",
  "state": "queued",
  "stop_requested_at": "stop_requested_at",
  "stopped_at": "stopped_at",
  "type": "work"
}
```

## Example (Claude Platform on AWS)

```bash
curl https://aws-external-anthropic.$AWS_REGION.api.aws/v1/environments/$ENVIRONMENT_ID/work/$WORK_ID \
    -H 'anthropic-version: 2026-10-21' \
    -H 'anthropic-beta: managed-agents-2026-04-01' \
    --aws-sigv4 "aws:amz:$AWS_REGION:aws-external-anthropic" \
    --user "$AWS_ACCESS_KEY_ID:$AWS_SECRET_ACCESS_KEY" \
    -H "x-amz-security-token: $AWS_SESSION_TOKEN" \
    -H "anthropic-workspace-id: $ANTHROPIC_AWS_WORKSPACE_ID"
```

## Example (Google Cloud, Anthropic managed)

```bash
curl https://claude.googleapis.com/v1/projects/$ANTHROPIC_GOOGLE_CLOUD_PROJECT/locations/global/workspaces/$ANTHROPIC_GOOGLE_CLOUD_WORKSPACE_ID/invoke/v1/environments/$ENVIRONMENT_ID/work/$WORK_ID \
    -H 'anthropic-version: 2026-10-21' \
    -H 'anthropic-beta: managed-agents-2026-04-01' \
    -H "Authorization: Bearer $(gcloud auth application-default print-access-token)"
```