---
title: Get Workspace
url: https://platform.claude.com/docs/en/api/beta/organization/workspaces/retrieve
---

# Get Workspace

**GET** `/v1/organizations/workspaces/{workspace_id}`

Get Workspace

## Path parameters

- `workspace_id: string`

  ID of the Workspace.

## Headers

- `"anthropic-version": optional string`

  The version of the Claude API you want to use.

  Read more about versioning and our version history [here](https://platform.claude.com/docs/en/api/versioning?sdk=http).

- `"anthropic-beta": optional array of AnthropicBeta`

  Optional. Send `efs-2026-10-01` in this header to use this endpoint's beta features: additional parameters, accepted values and response fields.

  - `string`

  - `"computer-use-2024-10-22"`

  - `"computer-use-2025-01-24"`

  - `"output-128k-2025-02-19"`

  - `"mcp-client-2025-04-04"`

  - `"mcp-client-2025-11-20"`

  - `"dev-full-thinking-2025-05-14"`

  - `"interleaved-thinking-2025-05-14"`

  - `"code-execution-2025-05-22"`

  - `"context-1m-2025-08-07"`

  - `"context-management-2025-06-27"`

  - `"model-context-window-exceeded-2025-08-26"`

  - `"fast-mode-2026-02-01"`

  - `"output-300k-2026-03-24"`

  - `"user-profiles-2026-03-24"`

  - `"user-profiles-2026-08-18"`

  - `"user-profiles-2026-09-04"`

  - `"advisor-tool-2026-03-01"`

  - `"managed-agents-2026-04-01"`

  - `"dreaming-2026-04-21"`

  - `"thinking-token-count-2026-05-13"`

  - `"server-side-fallback-2026-06-01"`

  - `"server-side-fallback-2026-07-01"`

  - `"fallback-credit-2026-06-01"`

  - `"fallback-credit-2026-07-01"`

  - `"agent-memory-2026-07-22"`

  - `"mid-conversation-tool-changes-2026-07-01"`

  - `"compact-2026-01-12"`

  - `"computer-use-2025-11-24"`

  - `"mcp-tunnels-2026-06-22"`

  - `"structured-outputs-2025-11-13"`

  - `"task-budgets-2026-03-13"`

  - `"thinking-display-updates-2026-08-18"`

  - `"mid-conversation-output-config-2026-07-01"`

  - `"thinking-binding-controls-2026-08-01"`

  - `"mid-conversation-system-clear-at-2026-08-21"`

  - `"compact-2026-09-04"`

  - `"inline-tools-2026-09-15"`

  - `"mcp-client-2026-09-15"`

  - `"ce-plugins-2026-09-01"`

  - `"spend-limit-reads-2026-09-26"`

  - `"telemetry-destinations-2026-08-11"`

  - `"webhooks-2026-10-07"`

  - `"admin-user-sign-out-2026-10-08"`

  - `"message-threads-2026-08-12"`

  - `"analytics-usage-cost-2026-08-24"`

  - `"experimental-claude-tag-2026-10-21"`

  - `"admin-ip-allowlist-2026-10-22"`

  - `"ce-claude-code-managed-settings-2026-10-06"`

  - `"ce-connectors-2026-09-16"`

  - `"ce-project-tags-2026-10-09"`

  - `"efs-2026-10-01"`

  - `"google-managed-data-controls-2026-09-01"`

  - `"mcp-client-2026-11-21"`

  - `"platform-efs-attestation-2026-11-05"`

  - `"resumption-2026-10-08"`

  - `"thinking-display-titles-2026-12-01"`

  - `"user-profiles-billing-2026-10-01"`

## Returns

- `BetaWorkspace object`

  - `type: "workspace"`

    Object type.

    For Workspaces, this is always `"workspace"`.

    default: workspace

  - `id: string`

    ID of the Workspace.

  - `archived_at: string or null`

    RFC 3339 datetime string indicating when the Workspace was archived, or `null` if the Workspace is not archived.

    format: date-time

  - `compartment_id: string`

    Identifier for this Workspace's encryption compartment. When you configure an
    AWS KMS customer-managed encryption key (CMEK) that isn't bound to a user
    profile, reference this value in your KMS key-policy condition so the key is
    scoped to this compartment. On GCP and Azure, Anthropic enforces the compartment
    binding automatically; you do not need to reference this value in your key
    configuration. See the CMEK integration guide for the required key
    configuration; unless your organization is on Claude Platform on AWS, it
    includes a separate value used during key validation. On Claude Platform on AWS
    there is no separate validation value: your organization's own key is validated
    against this Workspace's own value when it is attached, so if its key policy
    uses the compartment condition, add this value to it before attaching the key.

  - `created_at: string`

    RFC 3339 datetime string indicating when the Workspace was created.

    format: date-time

  - `data_residency: BetaDataResidency`

    Data residency configuration.

    - `allowed_inference_geos: array of BetaAllowedInferenceGeo or "unrestricted"`

      Permitted inference geo values. 'unrestricted' means all geos are allowed.

      - `Geos = array of BetaAllowedInferenceGeo`

        - `"global"`

        - `"us"`

      - `"unrestricted"`

    - `default_inference_geo: "global" or "us"`

      Default inference geo applied when requests omit the parameter.

      - `"global"`

      - `"us"`

    - `workspace_geo: "us"`

      Geographic region for workspace data storage. Immutable after creation.

  - `display_color: string`

    Hex color code representing the Workspace in the Anthropic Console.

  - `external_key_id: string or null`

    ID of the customer-managed encryption key (CMEK) configuration to use for this
    Workspace. Setting this field requires CMEK to be enabled for your
    organization. When set, data stored for this Workspace is encrypted with the
    referenced key. Create key configurations with the External Keys API. On
    Claude Platform on AWS the value for an AWS KMS key is the key's ARN, and your
    organization's own key must be a single-Region key in the same Region as the
    Workspace. If that key is outside the Workspace's AWS account, it can be attached
    only by updating an active Workspace. On that platform the key is validated
    against this Workspace when it is attached, so a key-policy problem is reported
    as an error on this request. This field is write-once: once a key is attached to
    a Workspace it cannot be detached or replaced. To rotate key material, rotate
    the underlying key on your cloud KMS; the `external_key_id` stays the same.

  - `name: string`

    Name of the Workspace.

  - `tags: map[string]`

    User-defined tags as string key-value pairs. Keys may not begin with `anthropic`.

  - `user_profile_id: string or null`

    ID of the user profile attached to the Workspace, or null if it has none. Every inference request through a Workspace that has a user profile must name that profile.

  - `inference_data_privacy: optional BetaInferenceDataPrivacy`

    Where the Workspace's retained inference data and transcript copies go, and whether Anthropic's human review applies. The API returns this object only if you send `efs-2026-10-01` in the `anthropic-beta` header. The object includes `safeguards_storage` even if your organization doesn't have External Storage enabled. Each of the object's other fields appears only if the corresponding feature is enabled.

    - `human_review: optional BetaAnthropicHumanReview`

      The Workspace's human review setting. Human review is off only while this is `disabled` and Anthropic's approval stands.

      - `type: "disabled" or "enabled"`

        - `"disabled"`

        - `"enabled"`

    - `safeguards_storage: optional BetaStorageMember`

      Where the data Anthropic's safeguards systems retain for the Workspace goes. `external` sends it to the External Storage that `external_storage_id` names. `internal` means no External Storage: it goes to Anthropic's storage or, on a cloud provider's platform, to that provider's storage. `none` means that the organization's zero data retention applies, even if External Storage is still attached. A recent change may not have taken effect yet.

      - `BetaInternalStorage object`

        No External Storage for this purpose.

        - `type: "internal"`

          default: internal

      - `BetaExternalStorageMember object`

        The organization's External Storage that `external_storage_id` names.

        - `type: "external"`

          default: external

        - `external_storage_id: string`

          The External Storage ID, which starts with `estrg_`. Through Claude Platform on AWS, storage whose `provider_config.type` is `aws` has its bucket ARN as its ID instead: `arn:<partition>:s3:::<bucket_name>`, where `<partition>` is the partition of the bucket's region.

      - `BetaNoStorage object`

        The organization's zero data retention applies. For `safeguards_storage` only.

        - `type: "none"`

          default: none

    - `transcripts_storage: optional BetaStorageMember`

      Where copies of the Workspace's transcripts and its cases (Anthropic's safety findings about those transcripts) go. `external` sends them to the External Storage that `external_storage_id` names. `internal` means no External Storage, so no copies are made. A recent change may not have taken effect yet.

## Example

```bash
curl https://api.anthropic.com/v1/organizations/workspaces/$WORKSPACE_ID \
    -H 'anthropic-version: 2026-10-21' \
    -H "Authorization: Bearer $ANTHROPIC_API_KEY"
```

### Response (200)

```json
{
  "id": "wrkspc_01AbCdEfGhJkLmNpQrStUvWx",
  "archived_at": "2024-11-01T23:59:27.427722Z",
  "compartment_id": "f8a7b6c5-4d3e-4f1a-8b9c-0d1e2f3a4b5c",
  "created_at": "2024-10-30T23:58:27.427722Z",
  "data_residency": {
    "allowed_inference_geos": "unrestricted",
    "default_inference_geo": "global",
    "workspace_geo": "us"
  },
  "display_color": "#6C5BB9",
  "external_key_id": "ekey_01SDCCSbTxrXDpWc1phhtcfK",
  "name": "Workspace Name",
  "tags": {
    "env": "prod",
    "team": "platform"
  },
  "type": "workspace",
  "user_profile_id": "uprof_01SDCCSbTxrXDpWc1phhtcfK",
  "inference_data_privacy": {
    "human_review": {
      "type": "disabled"
    },
    "safeguards_storage": {
      "type": "internal"
    },
    "transcripts_storage": {
      "type": "internal"
    }
  }
}
```

## Example (Claude Platform on AWS)

```bash
curl https://aws-external-anthropic.$AWS_REGION.api.aws/v1/organizations/workspaces/$WORKSPACE_ID \
    -H 'anthropic-version: 2026-10-21' \
    --aws-sigv4 "aws:amz:$AWS_REGION:aws-external-anthropic" \
    --user "$AWS_ACCESS_KEY_ID:$AWS_SECRET_ACCESS_KEY" \
    -H "x-amz-security-token: $AWS_SESSION_TOKEN" \
    -H "anthropic-workspace-id: $ANTHROPIC_AWS_WORKSPACE_ID"
```

## Example (Google Cloud, Anthropic managed)

```bash
curl https://claude.googleapis.com/v1/projects/$ANTHROPIC_GOOGLE_CLOUD_PROJECT/locations/global/claudeOrganization/invoke/v1/organizations/workspaces/$WORKSPACE_ID \
    -H 'anthropic-version: 2026-10-21' \
    -H "Authorization: Bearer $(gcloud auth application-default print-access-token)"
```