---
title: Get Workspace Member
url: https://platform.claude.com/docs/en/api/beta/organization/workspaces/members/retrieve
---

# Get Workspace Member

**GET** `/v1/organizations/workspaces/{workspace_id}/members/{user_id}`

Get Workspace Member

## Path parameters

- `workspace_id: string`

  ID of the Workspace.

- `user_id: string`

  ID of the User.

## Headers

- `"anthropic-version": optional string`

  The version of the Claude API you want to use.

  Read more about versioning and our version history [here](https://platform.claude.com/docs/en/api/versioning?sdk=http).

## Returns

- `BetaWorkspaceMember object`

  - `type: "workspace_member"`

    Object type.

    For Workspace Members, this is always `"workspace_member"`.

    default: workspace_member

  - `user_id: string`

    ID of the User.

  - `workspace_id: string`

    ID of the Workspace.

  - `workspace_role: BetaWorkspaceRole`

    Role of the Workspace Member.

    - `"workspace_admin"`

    - `"workspace_billing"`

    - `"workspace_developer"`

    - `"workspace_restricted_developer"`

    - `"workspace_user"`

## Example

```bash
curl https://api.anthropic.com/v1/organizations/workspaces/$WORKSPACE_ID/members/$USER_ID \
    -H 'anthropic-version: 2026-10-21' \
    -H "Authorization: Bearer $ANTHROPIC_API_KEY"
```

### Response (200)

```json
{
  "type": "workspace_member",
  "user_id": "user_01WxYzAbCdEfGhJkMnPqRsTu",
  "workspace_id": "wrkspc_01AbCdEfGhJkLmNpQrStUvWx",
  "workspace_role": "workspace_admin"
}
```