---
title: Google
url: https://platform.claude.com/docs/en/api/beta/user_profiles/providers/google
---

# Google

## Google › Data Controls

### Get Google-Managed Data Controls

**GET** `/v1/user_profiles/{user_profile_id}/providers/google/data_controls`

Get the profile's encryption keys and storage buckets for Claude on Google Cloud's Agent Platform, with each region's status.

#### Path parameters

- `user_profile_id: string`

  The ID of the user profile whose Google-managed data controls to retrieve (`uprof_...`).

#### Headers

- `"anthropic-version": optional string`

  The version of the Claude API you want to use.

  Read more about versioning and our version history [here](https://platform.claude.com/docs/en/api/versioning?sdk=http).

- `"anthropic-beta": optional array of AnthropicBeta`

  This endpoint is in beta: requests must send `google-managed-data-controls-2026-09-01` in this header.

  - `string`

  - `"computer-use-2024-10-22"`

  - `"computer-use-2025-01-24"`

  - `"output-128k-2025-02-19"`

  - `"mcp-client-2025-04-04"`

  - `"mcp-client-2025-11-20"`

  - `"dev-full-thinking-2025-05-14"`

  - `"interleaved-thinking-2025-05-14"`

  - `"code-execution-2025-05-22"`

  - `"context-1m-2025-08-07"`

  - `"context-management-2025-06-27"`

  - `"model-context-window-exceeded-2025-08-26"`

  - `"fast-mode-2026-02-01"`

  - `"output-300k-2026-03-24"`

  - `"user-profiles-2026-03-24"`

  - `"user-profiles-2026-08-18"`

  - `"user-profiles-2026-09-04"`

  - `"advisor-tool-2026-03-01"`

  - `"managed-agents-2026-04-01"`

  - `"dreaming-2026-04-21"`

  - `"thinking-token-count-2026-05-13"`

  - `"server-side-fallback-2026-06-01"`

  - `"server-side-fallback-2026-07-01"`

  - `"fallback-credit-2026-06-01"`

  - `"fallback-credit-2026-07-01"`

  - `"agent-memory-2026-07-22"`

  - `"mid-conversation-tool-changes-2026-07-01"`

  - `"compact-2026-01-12"`

  - `"computer-use-2025-11-24"`

  - `"mcp-tunnels-2026-06-22"`

  - `"structured-outputs-2025-11-13"`

  - `"task-budgets-2026-03-13"`

  - `"thinking-display-updates-2026-08-18"`

  - `"mid-conversation-output-config-2026-07-01"`

  - `"thinking-binding-controls-2026-08-01"`

  - `"mid-conversation-system-clear-at-2026-08-21"`

  - `"compact-2026-09-04"`

  - `"inline-tools-2026-09-15"`

  - `"mcp-client-2026-09-15"`

  - `"ce-plugins-2026-09-01"`

  - `"spend-limit-reads-2026-09-26"`

  - `"telemetry-destinations-2026-08-11"`

  - `"webhooks-2026-10-07"`

  - `"admin-user-sign-out-2026-10-08"`

  - `"message-threads-2026-08-12"`

  - `"analytics-usage-cost-2026-08-24"`

  - `"experimental-claude-tag-2026-10-21"`

  - `"admin-ip-allowlist-2026-10-22"`

  - `"ce-claude-code-managed-settings-2026-10-06"`

  - `"ce-connectors-2026-09-16"`

  - `"ce-project-tags-2026-10-09"`

  - `"efs-2026-10-01"`

  - `"google-managed-data-controls-2026-09-01"`

  - `"mcp-client-2026-11-21"`

  - `"platform-efs-attestation-2026-11-05"`

  - `"resumption-2026-10-08"`

  - `"thinking-display-titles-2026-12-01"`

  - `"user-profiles-billing-2026-10-01"`

- `"anthropic-workspace-id": optional string`

  Optional header to select the Workspace for this request. The value is a Workspace ID (for example, `wrkspc_011CZkZaBF1tNoB5wlCeusgy`).

  Only needed for credentials that can act on more than one Workspace. A credential that belongs to a specific Workspace may omit it; if sent, it must match that Workspace.

#### Returns

- `BetaGoogleManagedDataControls object`

  A user profile's encryption key and storage bucket settings for Claude on Google Cloud's Agent Platform. Every user profile has one of these objects. You can read and update it, but not create or delete it. Keys and buckets are set for each region. A request's region depends on the Google endpoint it is sent to: `us` is the US multi-region endpoint and the regional endpoint of every location whose name starts with `us-`, `eu` is the EU multi-region endpoint and the regional endpoint of every location whose name starts with `europe-`, `sg` is the `asia-southeast1` regional endpoint, and `global` is the global endpoint, wherever Google serves the request. Anthropic may add regions.

  - `type: "google_managed_data_controls"`

    Object type. Always `google_managed_data_controls`.

  - `bucket_label_value: string`

    The label value that every bucket set up for this profile must have. It never changes.

  - `cmek: BetaGoogleManagedCMEKControl`

    The customer-managed encryption key control: the key in the end customer's Google Cloud KMS that is set for each region.

    - `BetaGoogleManagedCMEKDisabled object`

      The control is off and has no keys.

      - `type: "disabled"`

      - `retired_keys: array of BetaGoogleManagedRetiredKey`

        Keys that a region has retired, earliest `expires_at` first.

        - `expires_at: string`

          When this entry is removed, in RFC 3339 format.

          format: date-time

        - `external_key_id: string`

          The ID of the retired External Key (`ekey_...`).

        - `region: string`

          The code of the region that retired the key.

    - `BetaGoogleManagedCMEKEnabled object`

      The control is on and has a key for at least one region.

      - `type: "enabled"`

      - `external_key_ids: map[string]`

        The ID of the External Key configured for each region (`ekey_...`), keyed by region code. A region with no key is left out.

      - `retired_keys: array of BetaGoogleManagedRetiredKey`

        Keys that a region has retired, earliest `expires_at` first.

        - `expires_at: string`

          When this entry is removed, in RFC 3339 format.

          format: date-time

        - `external_key_id: string`

          The ID of the retired External Key (`ekey_...`).

        - `region: string`

          The code of the region that retired the key.

      - `status: map[BetaGoogleManagedCMEKRegionStatus]`

        Each region's status for the control, keyed by region code. A region that your organization is not offered may have no entry, and Anthropic may add regions.

        - `BetaGoogleManagedCMEKRegionNotConfigured object`

          No key is set for this region.

          - `type: "not_configured"`

          - `effective_external_key_id: string or null`

            The ID of the External Key that the region applies now (`ekey_...`). While a replacement key is `pending` or `failed`, this is the previous key. `null` when the region applies no key.

        - `BetaGoogleManagedCMEKRegionPending object`

          The region is validating the configured key, or the key has passed validation and the region has not started to apply it.

          - `type: "pending"`

          - `effective_external_key_id: string or null`

            The ID of the External Key that the region applies now (`ekey_...`). While a replacement key is `pending` or `failed`, this is the previous key. `null` when the region applies no key.

          - `error: string or null`

            Why the latest validation attempt failed. `null` when no attempt has failed.

        - `BetaGoogleManagedCMEKRegionActive object`

          The configured key passed validation, and the region applies it.

          - `type: "active"`

          - `effective_external_key_id: string or null`

            The ID of the External Key that the region applies now (`ekey_...`). While a replacement key is `pending` or `failed`, this is the previous key. `null` when the region applies no key.

          - `error: string or null`

            Why Google Cloud KMS refused the region's latest use of the key. `null` when the region has no refusal to report. A `null` does not mean that the key works.

          - `last_checked_at: string or null`

            When the region last got a successful answer from Google Cloud KMS for the key, in RFC 3339 format. `null` when it has none to report.

            format: date-time

          - `validated_at: string`

            When the status last became `active`, in RFC 3339 format.

            format: date-time

        - `BetaGoogleManagedCMEKRegionFailed object`

          The region stopped retrying validation before the configured key passed. To restart validation, send the region a key again. It can be the same key.

          - `type: "failed"`

          - `effective_external_key_id: string or null`

            The ID of the External Key that the region applies now (`ekey_...`). While a replacement key is `pending` or `failed`, this is the previous key. `null` when the region applies no key.

          - `error: string`

            Why the region cannot use the configured key.

        - `BetaGoogleManagedCMEKRegionSuspended object`

          Anthropic has withdrawn or paused its approval of customer-managed keys for this profile, so the region does not apply the control.

          - `type: "suspended"`

          - `effective_external_key_id: string or null`

            The ID of the External Key that the region applies now (`ekey_...`). While a replacement key is `pending` or `failed`, this is the previous key. `null` when the region applies no key.

  - `storage: BetaGoogleManagedStorageControl`

    The customer-owned storage control: the end customer's Cloud Storage bucket that is set for each region.

    - `BetaGoogleManagedStorageDisabled object`

      The control is off and has no buckets.

      - `type: "disabled"`

      - `retired_buckets: array of BetaGoogleManagedRetiredBucket`

        Buckets that a region has retired, earliest `expires_at` first.

        - `bucket_name: string`

          The bucket's Cloud Storage name.

        - `expires_at: string`

          When this entry is removed, in RFC 3339 format.

          format: date-time

        - `project_number: string`

          The number of the Google Cloud project that holds the bucket, in decimal.

        - `region: string`

          The code of the region that retired the bucket.

    - `BetaGoogleManagedStorageEnabled object`

      The control is on and has a bucket for at least one region.

      - `type: "enabled"`

      - `buckets: map[BetaGoogleManagedStorageBucket]`

        The bucket configured for each region, keyed by region code. A region with no bucket is left out.

        - `bucket_name: string`

          The bucket's Cloud Storage name.

        - `kms_key_name: string or null`

          The resource name of the Cloud KMS key that the bucket encrypts objects under by default. `null` until the region has confirmed the bucket, and when the bucket has no default key.

        - `location: string or null`

          The bucket's location, as Cloud Storage reports it. `null` until the region has confirmed the bucket.

        - `project_id: string or null`

          The ID of the project that holds the bucket. `null` until the region has confirmed the bucket.

        - `project_number: string`

          The number of the Google Cloud project that holds the bucket, in decimal.

      - `retired_buckets: array of BetaGoogleManagedRetiredBucket`

        Buckets that a region has retired, earliest `expires_at` first.

        - `bucket_name: string`

          The bucket's Cloud Storage name.

        - `expires_at: string`

          When this entry is removed, in RFC 3339 format.

          format: date-time

        - `project_number: string`

          The number of the Google Cloud project that holds the bucket, in decimal.

        - `region: string`

          The code of the region that retired the bucket.

      - `status: map[BetaGoogleManagedStorageRegionStatus]`

        Each region's status for the control, keyed by region code. A region that your organization is not offered may have no entry, and Anthropic may add regions.

        - `BetaGoogleManagedStorageRegionNotConfigured object`

          No bucket is set for this region.

          - `type: "not_configured"`

          - `effective_bucket: BetaGoogleManagedBucketReference or null`

            The bucket that the region applies now. While a replacement bucket is `pending` or `failed`, this is the previous bucket. `null` when the region applies no bucket.

            - `bucket_name: string`

              The bucket's Cloud Storage name.

            - `project_number: string`

              The number of the Google Cloud project that holds the bucket, in decimal.

        - `BetaGoogleManagedStorageRegionPending object`

          The region is verifying the configured bucket.

          - `type: "pending"`

          - `effective_bucket: BetaGoogleManagedBucketReference or null`

            The bucket that the region applies now. While a replacement bucket is `pending` or `failed`, this is the previous bucket. `null` when the region applies no bucket.

          - `failed_checks: array of BetaGoogleManagedStorageFailedCheck`

            The checks that the latest reported verification attempt failed. Empty when none has failed.

            - `check: "label_mismatch" or "location_mismatch" or "encryption" or 8 more`

              Which check failed, such as `label_mismatch` or `grant_mismatch`. Anthropic may add values.

              - `"label_mismatch"`

              - `"location_mismatch"`

              - `"encryption"`

              - `"versioning"`

              - `"bucket_settings"`

              - `"lifecycle_rules"`

              - `"deletion_policy"`

              - `"grant_mismatch"`

              - `"kms_key_refused"`

              - `"probe_failed"`

              - `"project_not_verified"`

            - `message: string`

              What failed and, where the end customer can fix it, what to change.

            - `role: "ingest" or "read" or "maintenance" or 2 more or null`

              On a check about one of the accounts that Anthropic uses to reach the bucket, that account's kind of access, such as `ingest`. `null` on any other check. Anthropic may add values.

              - `"ingest"`

              - `"read"`

              - `"maintenance"`

              - `"media_erasure"`

              - `"verify"`

        - `BetaGoogleManagedStorageRegionActive object`

          The configured bucket passed verification, and the region applies it.

          - `type: "active"`

          - `effective_bucket: BetaGoogleManagedBucketReference or null`

            The bucket that the region applies now. While a replacement bucket is `pending` or `failed`, this is the previous bucket. `null` when the region applies no bucket.

          - `failed_checks: array of BetaGoogleManagedStorageFailedCheck`

            The checks that the latest reported daily verification failed. Empty when it passed.

            - `check: "label_mismatch" or "location_mismatch" or "encryption" or 8 more`

              Which check failed, such as `label_mismatch` or `grant_mismatch`. Anthropic may add values.

            - `message: string`

              What failed and, where the end customer can fix it, what to change.

            - `role: "ingest" or "read" or "maintenance" or 2 more or null`

              On a check about one of the accounts that Anthropic uses to reach the bucket, that account's kind of access, such as `ingest`. `null` on any other check. Anthropic may add values.

          - `validated_at: string`

            When the status last became `active`, in RFC 3339 format.

            format: date-time

        - `BetaGoogleManagedStorageRegionFailed object`

          The region stopped retrying verification before the configured bucket passed. To restart verification, send the region a bucket again. It can be the same bucket.

          - `type: "failed"`

          - `effective_bucket: BetaGoogleManagedBucketReference or null`

            The bucket that the region applies now. While a replacement bucket is `pending` or `failed`, this is the previous bucket. `null` when the region applies no bucket.

          - `failed_checks: array of BetaGoogleManagedStorageFailedCheck`

            The checks that the last reported verification attempt failed.

            - `check: "label_mismatch" or "location_mismatch" or "encryption" or 8 more`

              Which check failed, such as `label_mismatch` or `grant_mismatch`. Anthropic may add values.

            - `message: string`

              What failed and, where the end customer can fix it, what to change.

            - `role: "ingest" or "read" or "maintenance" or 2 more or null`

              On a check about one of the accounts that Anthropic uses to reach the bucket, that account's kind of access, such as `ingest`. `null` on any other check. Anthropic may add values.

        - `BetaGoogleManagedStorageRegionSuspended object`

          Anthropic has withdrawn or paused its approval of customer-owned storage for this profile, so the region does not apply the control.

          - `type: "suspended"`

          - `effective_bucket: BetaGoogleManagedBucketReference or null`

            The bucket that the region applies now. While a replacement bucket is `pending` or `failed`, this is the previous bucket. `null` when the region applies no bucket.

  - `updated_at: string`

    When an update last changed a control, or a region's status last changed, in RFC 3339 format. A region that starts or stops reading `suspended`, a change to `last_checked_at` alone, and the removal of a retired entry do not count.

    format: date-time

  - `user_profile_id: string`

    The ID of the user profile that these controls belong to (`uprof_...`).

#### Example

```bash
curl https://api.anthropic.com/v1/user_profiles/$USER_PROFILE_ID/providers/google/data_controls \
    -H 'anthropic-version: 2026-10-21' \
    -H 'anthropic-beta: user-profiles-2026-09-04,google-managed-data-controls-2026-09-01' \
    -H "Authorization: Bearer $ANTHROPIC_API_KEY"
```

##### Response (200)

```json
{
  "bucket_label_value": "2f6d8c3a-91b4-4e57-8a0c-d5e1f7b3a924",
  "cmek": {
    "retired_keys": [
      {
        "expires_at": "2026-09-29T09:14:03Z",
        "external_key_id": "ekey_01SDCCSbTxrXDpWc1phhtcfK",
        "region": "us"
      }
    ],
    "type": "disabled"
  },
  "storage": {
    "retired_buckets": [],
    "type": "disabled"
  },
  "type": "google_managed_data_controls",
  "updated_at": "2026-08-30T09:14:03Z",
  "user_profile_id": "uprof_011CZkZCu8hGbp5mYRQgUmz9"
}
```

### Update Google-Managed Data Controls

**POST** `/v1/user_profiles/{user_profile_id}/providers/google/data_controls`

Turn a control on or off, or change the key or bucket set for a region. Controls and regions that you leave out stay as they are.

#### Path parameters

- `user_profile_id: string`

  The ID of the user profile whose Google-managed data controls to update (`uprof_...`).

#### Headers

- `"anthropic-version": optional string`

  The version of the Claude API you want to use.

  Read more about versioning and our version history [here](https://platform.claude.com/docs/en/api/versioning?sdk=http).

- `"anthropic-beta": optional array of AnthropicBeta`

  This endpoint is in beta: requests must send `google-managed-data-controls-2026-09-01` in this header.

  - `string`

  - `"computer-use-2024-10-22"`

  - `"computer-use-2025-01-24"`

  - `"output-128k-2025-02-19"`

  - `"mcp-client-2025-04-04"`

  - `"mcp-client-2025-11-20"`

  - `"dev-full-thinking-2025-05-14"`

  - `"interleaved-thinking-2025-05-14"`

  - `"code-execution-2025-05-22"`

  - `"context-1m-2025-08-07"`

  - `"context-management-2025-06-27"`

  - `"model-context-window-exceeded-2025-08-26"`

  - `"fast-mode-2026-02-01"`

  - `"output-300k-2026-03-24"`

  - `"user-profiles-2026-03-24"`

  - `"user-profiles-2026-08-18"`

  - `"user-profiles-2026-09-04"`

  - `"advisor-tool-2026-03-01"`

  - `"managed-agents-2026-04-01"`

  - `"dreaming-2026-04-21"`

  - `"thinking-token-count-2026-05-13"`

  - `"server-side-fallback-2026-06-01"`

  - `"server-side-fallback-2026-07-01"`

  - `"fallback-credit-2026-06-01"`

  - `"fallback-credit-2026-07-01"`

  - `"agent-memory-2026-07-22"`

  - `"mid-conversation-tool-changes-2026-07-01"`

  - `"compact-2026-01-12"`

  - `"computer-use-2025-11-24"`

  - `"mcp-tunnels-2026-06-22"`

  - `"structured-outputs-2025-11-13"`

  - `"task-budgets-2026-03-13"`

  - `"thinking-display-updates-2026-08-18"`

  - `"mid-conversation-output-config-2026-07-01"`

  - `"thinking-binding-controls-2026-08-01"`

  - `"mid-conversation-system-clear-at-2026-08-21"`

  - `"compact-2026-09-04"`

  - `"inline-tools-2026-09-15"`

  - `"mcp-client-2026-09-15"`

  - `"ce-plugins-2026-09-01"`

  - `"spend-limit-reads-2026-09-26"`

  - `"telemetry-destinations-2026-08-11"`

  - `"webhooks-2026-10-07"`

  - `"admin-user-sign-out-2026-10-08"`

  - `"message-threads-2026-08-12"`

  - `"analytics-usage-cost-2026-08-24"`

  - `"experimental-claude-tag-2026-10-21"`

  - `"admin-ip-allowlist-2026-10-22"`

  - `"ce-claude-code-managed-settings-2026-10-06"`

  - `"ce-connectors-2026-09-16"`

  - `"ce-project-tags-2026-10-09"`

  - `"efs-2026-10-01"`

  - `"google-managed-data-controls-2026-09-01"`

  - `"mcp-client-2026-11-21"`

  - `"platform-efs-attestation-2026-11-05"`

  - `"resumption-2026-10-08"`

  - `"thinking-display-titles-2026-12-01"`

  - `"user-profiles-billing-2026-10-01"`

- `"anthropic-workspace-id": optional string`

  Optional header to select the Workspace for this request. The value is a Workspace ID (for example, `wrkspc_011CZkZaBF1tNoB5wlCeusgy`).

  Only needed for credentials that can act on more than one Workspace. A credential that belongs to a specific Workspace may omit it; if sent, it must match that Workspace.

#### Body parameters

- `cmek: optional BetaGoogleManagedCMEKControlParams`

  The customer-managed encryption key control. Leave it out to keep the control as it is. Send `cmek`, `storage`, or both.

  - `BetaGoogleManagedCMEKDisabledParams object`

    Turns the control off and removes every region's key.

    - `type: "disabled"`

  - `BetaGoogleManagedCMEKEnabledParams object`

    Turns the control on, or changes its keys while it is on.

    - `type: "enabled"`

    - `external_key_ids: optional map[string] or null`

      The External Key to use in each region, keyed by region code, such as `us` or `eu`. An External Key ID (`ekey_...`) sets that region's key, `null` removes it, and a region you leave out keeps its key. While the control is on, at least one region must have a key.

- `storage: optional BetaGoogleManagedStorageControlParams`

  The customer-owned storage control. Leave it out to keep the control as it is. Send `cmek`, `storage`, or both.

  - `BetaGoogleManagedStorageDisabledParams object`

    Turns the control off and removes every region's bucket.

    - `type: "disabled"`

  - `BetaGoogleManagedStorageEnabledParams object`

    Turns the control on, or changes its buckets while it is on.

    - `type: "enabled"`

    - `buckets: optional map[BetaGoogleManagedBucketReference]`

      The bucket to use in each region, keyed by region code, such as `us` or `eu`. An object with `project_number` and `bucket_name` sets that region's bucket, `null` removes it, and a region you leave out keeps its bucket. A bucket can serve only one region. While the control is on, at least one region must have a bucket.

      - `bucket_name: string`

        The bucket's Cloud Storage name.

      - `project_number: string`

        The number of the Google Cloud project that holds the bucket, in decimal.

#### Returns

- `BetaGoogleManagedDataControls object`

  A user profile's encryption key and storage bucket settings for Claude on Google Cloud's Agent Platform. Every user profile has one of these objects. You can read and update it, but not create or delete it. Keys and buckets are set for each region. A request's region depends on the Google endpoint it is sent to: `us` is the US multi-region endpoint and the regional endpoint of every location whose name starts with `us-`, `eu` is the EU multi-region endpoint and the regional endpoint of every location whose name starts with `europe-`, `sg` is the `asia-southeast1` regional endpoint, and `global` is the global endpoint, wherever Google serves the request. Anthropic may add regions.

  - `type: "google_managed_data_controls"`

    Object type. Always `google_managed_data_controls`.

  - `bucket_label_value: string`

    The label value that every bucket set up for this profile must have. It never changes.

  - `cmek: BetaGoogleManagedCMEKControl`

    The customer-managed encryption key control: the key in the end customer's Google Cloud KMS that is set for each region.

    - `BetaGoogleManagedCMEKDisabled object`

      The control is off and has no keys.

      - `type: "disabled"`

      - `retired_keys: array of BetaGoogleManagedRetiredKey`

        Keys that a region has retired, earliest `expires_at` first.

        - `expires_at: string`

          When this entry is removed, in RFC 3339 format.

          format: date-time

        - `external_key_id: string`

          The ID of the retired External Key (`ekey_...`).

        - `region: string`

          The code of the region that retired the key.

    - `BetaGoogleManagedCMEKEnabled object`

      The control is on and has a key for at least one region.

      - `type: "enabled"`

      - `external_key_ids: map[string]`

        The ID of the External Key configured for each region (`ekey_...`), keyed by region code. A region with no key is left out.

      - `retired_keys: array of BetaGoogleManagedRetiredKey`

        Keys that a region has retired, earliest `expires_at` first.

        - `expires_at: string`

          When this entry is removed, in RFC 3339 format.

          format: date-time

        - `external_key_id: string`

          The ID of the retired External Key (`ekey_...`).

        - `region: string`

          The code of the region that retired the key.

      - `status: map[BetaGoogleManagedCMEKRegionStatus]`

        Each region's status for the control, keyed by region code. A region that your organization is not offered may have no entry, and Anthropic may add regions.

        - `BetaGoogleManagedCMEKRegionNotConfigured object`

          No key is set for this region.

          - `type: "not_configured"`

          - `effective_external_key_id: string or null`

            The ID of the External Key that the region applies now (`ekey_...`). While a replacement key is `pending` or `failed`, this is the previous key. `null` when the region applies no key.

        - `BetaGoogleManagedCMEKRegionPending object`

          The region is validating the configured key, or the key has passed validation and the region has not started to apply it.

          - `type: "pending"`

          - `effective_external_key_id: string or null`

            The ID of the External Key that the region applies now (`ekey_...`). While a replacement key is `pending` or `failed`, this is the previous key. `null` when the region applies no key.

          - `error: string or null`

            Why the latest validation attempt failed. `null` when no attempt has failed.

        - `BetaGoogleManagedCMEKRegionActive object`

          The configured key passed validation, and the region applies it.

          - `type: "active"`

          - `effective_external_key_id: string or null`

            The ID of the External Key that the region applies now (`ekey_...`). While a replacement key is `pending` or `failed`, this is the previous key. `null` when the region applies no key.

          - `error: string or null`

            Why Google Cloud KMS refused the region's latest use of the key. `null` when the region has no refusal to report. A `null` does not mean that the key works.

          - `last_checked_at: string or null`

            When the region last got a successful answer from Google Cloud KMS for the key, in RFC 3339 format. `null` when it has none to report.

            format: date-time

          - `validated_at: string`

            When the status last became `active`, in RFC 3339 format.

            format: date-time

        - `BetaGoogleManagedCMEKRegionFailed object`

          The region stopped retrying validation before the configured key passed. To restart validation, send the region a key again. It can be the same key.

          - `type: "failed"`

          - `effective_external_key_id: string or null`

            The ID of the External Key that the region applies now (`ekey_...`). While a replacement key is `pending` or `failed`, this is the previous key. `null` when the region applies no key.

          - `error: string`

            Why the region cannot use the configured key.

        - `BetaGoogleManagedCMEKRegionSuspended object`

          Anthropic has withdrawn or paused its approval of customer-managed keys for this profile, so the region does not apply the control.

          - `type: "suspended"`

          - `effective_external_key_id: string or null`

            The ID of the External Key that the region applies now (`ekey_...`). While a replacement key is `pending` or `failed`, this is the previous key. `null` when the region applies no key.

  - `storage: BetaGoogleManagedStorageControl`

    The customer-owned storage control: the end customer's Cloud Storage bucket that is set for each region.

    - `BetaGoogleManagedStorageDisabled object`

      The control is off and has no buckets.

      - `type: "disabled"`

      - `retired_buckets: array of BetaGoogleManagedRetiredBucket`

        Buckets that a region has retired, earliest `expires_at` first.

        - `bucket_name: string`

          The bucket's Cloud Storage name.

        - `expires_at: string`

          When this entry is removed, in RFC 3339 format.

          format: date-time

        - `project_number: string`

          The number of the Google Cloud project that holds the bucket, in decimal.

        - `region: string`

          The code of the region that retired the bucket.

    - `BetaGoogleManagedStorageEnabled object`

      The control is on and has a bucket for at least one region.

      - `type: "enabled"`

      - `buckets: map[BetaGoogleManagedStorageBucket]`

        The bucket configured for each region, keyed by region code. A region with no bucket is left out.

        - `bucket_name: string`

          The bucket's Cloud Storage name.

        - `kms_key_name: string or null`

          The resource name of the Cloud KMS key that the bucket encrypts objects under by default. `null` until the region has confirmed the bucket, and when the bucket has no default key.

        - `location: string or null`

          The bucket's location, as Cloud Storage reports it. `null` until the region has confirmed the bucket.

        - `project_id: string or null`

          The ID of the project that holds the bucket. `null` until the region has confirmed the bucket.

        - `project_number: string`

          The number of the Google Cloud project that holds the bucket, in decimal.

      - `retired_buckets: array of BetaGoogleManagedRetiredBucket`

        Buckets that a region has retired, earliest `expires_at` first.

        - `bucket_name: string`

          The bucket's Cloud Storage name.

        - `expires_at: string`

          When this entry is removed, in RFC 3339 format.

          format: date-time

        - `project_number: string`

          The number of the Google Cloud project that holds the bucket, in decimal.

        - `region: string`

          The code of the region that retired the bucket.

      - `status: map[BetaGoogleManagedStorageRegionStatus]`

        Each region's status for the control, keyed by region code. A region that your organization is not offered may have no entry, and Anthropic may add regions.

        - `BetaGoogleManagedStorageRegionNotConfigured object`

          No bucket is set for this region.

          - `type: "not_configured"`

          - `effective_bucket: BetaGoogleManagedBucketReference or null`

            The bucket that the region applies now. While a replacement bucket is `pending` or `failed`, this is the previous bucket. `null` when the region applies no bucket.

            - `bucket_name: string`

              The bucket's Cloud Storage name.

            - `project_number: string`

              The number of the Google Cloud project that holds the bucket, in decimal.

        - `BetaGoogleManagedStorageRegionPending object`

          The region is verifying the configured bucket.

          - `type: "pending"`

          - `effective_bucket: BetaGoogleManagedBucketReference or null`

            The bucket that the region applies now. While a replacement bucket is `pending` or `failed`, this is the previous bucket. `null` when the region applies no bucket.

          - `failed_checks: array of BetaGoogleManagedStorageFailedCheck`

            The checks that the latest reported verification attempt failed. Empty when none has failed.

            - `check: "label_mismatch" or "location_mismatch" or "encryption" or 8 more`

              Which check failed, such as `label_mismatch` or `grant_mismatch`. Anthropic may add values.

              - `"label_mismatch"`

              - `"location_mismatch"`

              - `"encryption"`

              - `"versioning"`

              - `"bucket_settings"`

              - `"lifecycle_rules"`

              - `"deletion_policy"`

              - `"grant_mismatch"`

              - `"kms_key_refused"`

              - `"probe_failed"`

              - `"project_not_verified"`

            - `message: string`

              What failed and, where the end customer can fix it, what to change.

            - `role: "ingest" or "read" or "maintenance" or 2 more or null`

              On a check about one of the accounts that Anthropic uses to reach the bucket, that account's kind of access, such as `ingest`. `null` on any other check. Anthropic may add values.

              - `"ingest"`

              - `"read"`

              - `"maintenance"`

              - `"media_erasure"`

              - `"verify"`

        - `BetaGoogleManagedStorageRegionActive object`

          The configured bucket passed verification, and the region applies it.

          - `type: "active"`

          - `effective_bucket: BetaGoogleManagedBucketReference or null`

            The bucket that the region applies now. While a replacement bucket is `pending` or `failed`, this is the previous bucket. `null` when the region applies no bucket.

          - `failed_checks: array of BetaGoogleManagedStorageFailedCheck`

            The checks that the latest reported daily verification failed. Empty when it passed.

            - `check: "label_mismatch" or "location_mismatch" or "encryption" or 8 more`

              Which check failed, such as `label_mismatch` or `grant_mismatch`. Anthropic may add values.

            - `message: string`

              What failed and, where the end customer can fix it, what to change.

            - `role: "ingest" or "read" or "maintenance" or 2 more or null`

              On a check about one of the accounts that Anthropic uses to reach the bucket, that account's kind of access, such as `ingest`. `null` on any other check. Anthropic may add values.

          - `validated_at: string`

            When the status last became `active`, in RFC 3339 format.

            format: date-time

        - `BetaGoogleManagedStorageRegionFailed object`

          The region stopped retrying verification before the configured bucket passed. To restart verification, send the region a bucket again. It can be the same bucket.

          - `type: "failed"`

          - `effective_bucket: BetaGoogleManagedBucketReference or null`

            The bucket that the region applies now. While a replacement bucket is `pending` or `failed`, this is the previous bucket. `null` when the region applies no bucket.

          - `failed_checks: array of BetaGoogleManagedStorageFailedCheck`

            The checks that the last reported verification attempt failed.

            - `check: "label_mismatch" or "location_mismatch" or "encryption" or 8 more`

              Which check failed, such as `label_mismatch` or `grant_mismatch`. Anthropic may add values.

            - `message: string`

              What failed and, where the end customer can fix it, what to change.

            - `role: "ingest" or "read" or "maintenance" or 2 more or null`

              On a check about one of the accounts that Anthropic uses to reach the bucket, that account's kind of access, such as `ingest`. `null` on any other check. Anthropic may add values.

        - `BetaGoogleManagedStorageRegionSuspended object`

          Anthropic has withdrawn or paused its approval of customer-owned storage for this profile, so the region does not apply the control.

          - `type: "suspended"`

          - `effective_bucket: BetaGoogleManagedBucketReference or null`

            The bucket that the region applies now. While a replacement bucket is `pending` or `failed`, this is the previous bucket. `null` when the region applies no bucket.

  - `updated_at: string`

    When an update last changed a control, or a region's status last changed, in RFC 3339 format. A region that starts or stops reading `suspended`, a change to `last_checked_at` alone, and the removal of a retired entry do not count.

    format: date-time

  - `user_profile_id: string`

    The ID of the user profile that these controls belong to (`uprof_...`).

#### Example

```bash
curl https://api.anthropic.com/v1/user_profiles/$USER_PROFILE_ID/providers/google/data_controls \
    -H 'Content-Type: application/json' \
    -H 'anthropic-version: 2026-10-21' \
    -H 'anthropic-beta: user-profiles-2026-09-04,google-managed-data-controls-2026-09-01' \
    -H "Authorization: Bearer $ANTHROPIC_API_KEY" \
    -d '{
          "cmek": {
            "type": "enabled",
            "external_key_ids": {
              "us": "ekey_01SDCCSbTxrXDpWc1phhtcfK"
            }
          }
        }'
```

##### Response (200)

```json
{
  "bucket_label_value": "2f6d8c3a-91b4-4e57-8a0c-d5e1f7b3a924",
  "cmek": {
    "retired_keys": [
      {
        "expires_at": "2026-09-29T09:14:03Z",
        "external_key_id": "ekey_01SDCCSbTxrXDpWc1phhtcfK",
        "region": "us"
      }
    ],
    "type": "disabled"
  },
  "storage": {
    "retired_buckets": [],
    "type": "disabled"
  },
  "type": "google_managed_data_controls",
  "updated_at": "2026-08-30T09:14:03Z",
  "user_profile_id": "uprof_011CZkZCu8hGbp5mYRQgUmz9"
}
```