---
title: Google
url: https://platform.claude.com/docs/en/api/beta/organization/providers/google
---

# Google

## Google › Projects › Data Controls

### Get Google-Managed Project Data Controls

**GET** `/v1/organizations/providers/google/projects/{project_number}/data_controls`

Get a Google Cloud project's encryption keys and storage buckets for Claude on Google Cloud's Agent Platform, with each region's status.

Your organization must have proved that it owns the project.

#### Path parameters

- `project_number: string`

  The Google Cloud project's number, such as `123456789012`, not its project ID.

#### Headers

- `"anthropic-version": optional string`

  The version of the Claude API you want to use.

  Read more about versioning and our version history [here](https://platform.claude.com/docs/en/api/versioning?sdk=http).

- `"anthropic-beta": array of AnthropicBeta`

  This endpoint is in beta: requests must send `google-managed-data-controls-2026-09-01` in this header.

  - `string`

  - `"computer-use-2024-10-22"`

  - `"computer-use-2025-01-24"`

  - `"output-128k-2025-02-19"`

  - `"mcp-client-2025-04-04"`

  - `"mcp-client-2025-11-20"`

  - `"dev-full-thinking-2025-05-14"`

  - `"interleaved-thinking-2025-05-14"`

  - `"code-execution-2025-05-22"`

  - `"context-1m-2025-08-07"`

  - `"context-management-2025-06-27"`

  - `"model-context-window-exceeded-2025-08-26"`

  - `"fast-mode-2026-02-01"`

  - `"output-300k-2026-03-24"`

  - `"user-profiles-2026-03-24"`

  - `"user-profiles-2026-08-18"`

  - `"user-profiles-2026-09-04"`

  - `"advisor-tool-2026-03-01"`

  - `"managed-agents-2026-04-01"`

  - `"dreaming-2026-04-21"`

  - `"thinking-token-count-2026-05-13"`

  - `"server-side-fallback-2026-06-01"`

  - `"server-side-fallback-2026-07-01"`

  - `"fallback-credit-2026-06-01"`

  - `"fallback-credit-2026-07-01"`

  - `"agent-memory-2026-07-22"`

  - `"mid-conversation-tool-changes-2026-07-01"`

  - `"compact-2026-01-12"`

  - `"computer-use-2025-11-24"`

  - `"mcp-tunnels-2026-06-22"`

  - `"structured-outputs-2025-11-13"`

  - `"task-budgets-2026-03-13"`

  - `"thinking-display-updates-2026-08-18"`

  - `"mid-conversation-output-config-2026-07-01"`

  - `"thinking-binding-controls-2026-08-01"`

  - `"mid-conversation-system-clear-at-2026-08-21"`

  - `"compact-2026-09-04"`

  - `"inline-tools-2026-09-15"`

  - `"mcp-client-2026-09-15"`

  - `"ce-plugins-2026-09-01"`

  - `"spend-limit-reads-2026-09-26"`

  - `"telemetry-destinations-2026-08-11"`

  - `"webhooks-2026-10-07"`

  - `"admin-user-sign-out-2026-10-08"`

  - `"message-threads-2026-08-12"`

  - `"analytics-usage-cost-2026-08-24"`

  - `"experimental-claude-tag-2026-10-21"`

  - `"admin-ip-allowlist-2026-10-22"`

  - `"ce-claude-code-managed-settings-2026-10-06"`

  - `"ce-connectors-2026-09-16"`

  - `"ce-project-tags-2026-10-09"`

  - `"efs-2026-10-01"`

  - `"google-managed-data-controls-2026-09-01"`

  - `"mcp-client-2026-11-21"`

  - `"platform-efs-attestation-2026-11-05"`

  - `"resumption-2026-10-08"`

  - `"thinking-display-titles-2026-12-01"`

  - `"user-profiles-billing-2026-10-01"`

#### Returns

- `BetaGoogleManagedProjectDataControls object`

  A Google Cloud project's encryption key and storage bucket settings for Claude on Google Cloud's Agent Platform. Your organization has one of these objects for each Google Cloud project that it has proved it owns. You can read and update it, but not create or delete it. Keys and buckets are set for each region. A request's region depends on the Google endpoint it is sent to: `us` is the US multi-region endpoint and the regional endpoint of every location whose name starts with `us-`, `eu` is the EU multi-region endpoint and the regional endpoint of every location whose name starts with `europe-`, `sg` is the `asia-southeast1` regional endpoint, and `global` is the global endpoint, wherever Google serves the request. Anthropic may add regions.

  - `type: "google_managed_project_data_controls"`

    Object type. Always `google_managed_project_data_controls`.

    default: google_managed_project_data_controls

  - `cmek: BetaGoogleManagedProjectCMEKControl`

    The customer-managed encryption key control: the key in your Google Cloud KMS that is set for each region. It covers the project's requests that name no user profile, or a user profile that has no key of its own for the project.

    - `BetaGoogleManagedProjectCMEKDisabled object`

      The control is off and has no keys.

      - `type: "disabled"`

        default: disabled

      - `retired_keys: array of BetaGoogleManagedProjectRetiredKey`

        Keys that a region has retired, earliest `expires_at` first.

        - `expires_at: string`

          When this entry is removed, in RFC 3339 format.

          format: date-time

        - `external_key_id: string`

          The ID of the retired External Key (`ekey_...`).

        - `region: string`

          The code of the region that retired the key.

    - `BetaGoogleManagedProjectCMEKEnabled object`

      The control is on and has a key for at least one region.

      - `type: "enabled"`

        default: enabled

      - `external_key_ids: map[string]`

        The ID of the External Key configured for each region (`ekey_...`), keyed by region code. A region with no key is left out.

      - `retired_keys: array of BetaGoogleManagedProjectRetiredKey`

        Keys that a region has retired, earliest `expires_at` first.

        - `expires_at: string`

          When this entry is removed, in RFC 3339 format.

          format: date-time

        - `external_key_id: string`

          The ID of the retired External Key (`ekey_...`).

        - `region: string`

          The code of the region that retired the key.

      - `status: map[BetaGoogleManagedProjectCMEKRegionStatus]`

        Each region's status for the control, keyed by region code. A region that your organization is not offered may have no entry, and Anthropic may add regions.

        - `BetaGoogleManagedProjectCMEKRegionNotConfigured object`

          No key is set for this region.

          - `type: "not_configured"`

            default: not_configured

          - `effective_external_key_id: string or null`

            The ID of the External Key that the region applies now (`ekey_...`). While a replacement key is `pending` or `failed`, this is the previous key. `null` when the region applies no key.

        - `BetaGoogleManagedProjectCMEKRegionPending object`

          The region is validating the configured key, or the key has passed validation and the region has not started to apply it.

          - `type: "pending"`

            default: pending

          - `effective_external_key_id: string or null`

            The ID of the External Key that the region applies now (`ekey_...`). While a replacement key is `pending` or `failed`, this is the previous key. `null` when the region applies no key.

          - `error: string or null`

            Why the latest validation attempt failed. `null` when no attempt has failed.

        - `BetaGoogleManagedProjectCMEKRegionActive object`

          The configured key passed validation, and the region applies it.

          - `type: "active"`

            default: active

          - `effective_external_key_id: string or null`

            The ID of the External Key that the region applies now (`ekey_...`). While a replacement key is `pending` or `failed`, this is the previous key. `null` when the region applies no key.

          - `error: string or null`

            Why Google Cloud KMS refused the region's latest use of the key. `null` when the region has no refusal to report. A `null` does not mean that the key works.

          - `last_checked_at: string or null`

            When the region last got a successful answer from Google Cloud KMS for the key, in RFC 3339 format. `null` when it has none to report.

            format: date-time

          - `validated_at: string`

            When the status last became `active`, in RFC 3339 format.

            format: date-time

        - `BetaGoogleManagedProjectCMEKRegionFailed object`

          The region stopped retrying validation before the configured key passed. To restart validation, send the region a key again. It can be the same key.

          - `type: "failed"`

            default: failed

          - `effective_external_key_id: string or null`

            The ID of the External Key that the region applies now (`ekey_...`). While a replacement key is `pending` or `failed`, this is the previous key. `null` when the region applies no key.

          - `error: string`

            Why the region cannot use the configured key.

        - `BetaGoogleManagedProjectCMEKRegionSuspended object`

          Anthropic has withdrawn or paused its approval of customer-managed keys for this project, so the region does not apply the control.

          - `type: "suspended"`

            default: suspended

          - `effective_external_key_id: string or null`

            The ID of the External Key that the region applies now (`ekey_...`). While a replacement key is `pending` or `failed`, this is the previous key. `null` when the region applies no key.

  - `project_number: string`

    The number of the Google Cloud project that these controls belong to, in decimal.

  - `storage: BetaGoogleManagedProjectStorageControl`

    The customer-owned storage control: your Cloud Storage bucket that is set for each region. It covers the project's requests that name no user profile, or a user profile that has no bucket of its own for the project.

    - `BetaGoogleManagedProjectStorageDisabled object`

      The control is off and has no buckets.

      - `type: "disabled"`

        default: disabled

      - `retired_buckets: array of BetaGoogleManagedProjectRetiredBucket`

        Buckets that a region has retired, earliest `expires_at` first.

        - `bucket_name: string`

          The bucket's Cloud Storage name.

        - `expires_at: string`

          When this entry is removed, in RFC 3339 format.

          format: date-time

        - `project_number: string`

          The number of the Google Cloud project that holds the bucket, in decimal.

        - `region: string`

          The code of the region that retired the bucket.

    - `BetaGoogleManagedProjectStorageEnabled object`

      The control is on and has a bucket for at least one region.

      - `type: "enabled"`

        default: enabled

      - `buckets: map[BetaGoogleManagedProjectStorageBucket]`

        The bucket configured for each region, keyed by region code. A region with no bucket is left out.

        - `bucket_name: string`

          The bucket's Cloud Storage name.

        - `kms_key_name: string or null`

          The resource name of the Cloud KMS key that the bucket encrypts objects under by default. `null` until the region has confirmed the bucket, and when the bucket has no default key.

        - `location: string or null`

          The bucket's location, as Cloud Storage reports it. `null` until the region has confirmed the bucket.

        - `project_id: string or null`

          The ID of the project that holds the bucket. `null` until the region has confirmed the bucket.

        - `project_number: string`

          The number of the Google Cloud project that holds the bucket, in decimal.

      - `retired_buckets: array of BetaGoogleManagedProjectRetiredBucket`

        Buckets that a region has retired, earliest `expires_at` first.

        - `bucket_name: string`

          The bucket's Cloud Storage name.

        - `expires_at: string`

          When this entry is removed, in RFC 3339 format.

          format: date-time

        - `project_number: string`

          The number of the Google Cloud project that holds the bucket, in decimal.

        - `region: string`

          The code of the region that retired the bucket.

      - `status: map[BetaGoogleManagedProjectStorageRegionStatus]`

        Each region's status for the control, keyed by region code. A region that your organization is not offered may have no entry, and Anthropic may add regions.

        - `BetaGoogleManagedProjectStorageRegionNotConfigured object`

          No bucket is set for this region.

          - `type: "not_configured"`

            default: not_configured

          - `effective_bucket: BetaGoogleManagedProjectEffectiveBucket or null`

            The bucket that the region applies now. While a replacement bucket is `pending` or `failed`, this is the previous bucket. `null` when the region applies no bucket.

            - `bucket_name: string`

              The bucket's Cloud Storage name.

            - `project_number: string`

              The number of the Google Cloud project that holds the bucket, in decimal.

        - `BetaGoogleManagedProjectStorageRegionPending object`

          The region is verifying the configured bucket.

          - `type: "pending"`

            default: pending

          - `effective_bucket: BetaGoogleManagedProjectEffectiveBucket or null`

            The bucket that the region applies now. While a replacement bucket is `pending` or `failed`, this is the previous bucket. `null` when the region applies no bucket.

          - `failed_checks: array of BetaGoogleManagedProjectStorageFailedCheck`

            The checks that the latest reported verification attempt failed. Empty when none has failed.

            - `check: "bucket_settings" or "deletion_policy" or "encryption" or 8 more`

              Which check failed, such as `label_mismatch` or `grant_mismatch`. Anthropic may add values.

              - `"bucket_settings"`

              - `"deletion_policy"`

              - `"encryption"`

              - `"grant_mismatch"`

              - `"kms_key_refused"`

              - `"label_mismatch"`

              - `"lifecycle_rules"`

              - `"location_mismatch"`

              - `"probe_failed"`

              - `"project_not_verified"`

              - `"versioning"`

            - `message: string`

              What failed and, where you can fix it, what to change.

            - `role: "ingest" or "maintenance" or "media_erasure" or 2 more or null`

              On a check about one of the accounts that Anthropic uses to reach the bucket, that account's kind of access, such as `ingest`. `null` on any other check. Anthropic may add values.

              - `"ingest"`

              - `"maintenance"`

              - `"media_erasure"`

              - `"read"`

              - `"verify"`

        - `BetaGoogleManagedProjectStorageRegionActive object`

          The configured bucket passed verification, and the region applies it.

          - `type: "active"`

            default: active

          - `effective_bucket: BetaGoogleManagedProjectEffectiveBucket or null`

            The bucket that the region applies now. While a replacement bucket is `pending` or `failed`, this is the previous bucket. `null` when the region applies no bucket.

          - `failed_checks: array of BetaGoogleManagedProjectStorageFailedCheck`

            The checks that the latest reported daily verification failed. Empty when it passed.

            - `check: "bucket_settings" or "deletion_policy" or "encryption" or 8 more`

              Which check failed, such as `label_mismatch` or `grant_mismatch`. Anthropic may add values.

            - `message: string`

              What failed and, where you can fix it, what to change.

            - `role: "ingest" or "maintenance" or "media_erasure" or 2 more or null`

              On a check about one of the accounts that Anthropic uses to reach the bucket, that account's kind of access, such as `ingest`. `null` on any other check. Anthropic may add values.

          - `validated_at: string`

            When the status last became `active`, in RFC 3339 format.

            format: date-time

        - `BetaGoogleManagedProjectStorageRegionFailed object`

          The region stopped retrying verification before the configured bucket passed. To restart verification, send the region a bucket again. It can be the same bucket.

          - `type: "failed"`

            default: failed

          - `effective_bucket: BetaGoogleManagedProjectEffectiveBucket or null`

            The bucket that the region applies now. While a replacement bucket is `pending` or `failed`, this is the previous bucket. `null` when the region applies no bucket.

          - `failed_checks: array of BetaGoogleManagedProjectStorageFailedCheck`

            The checks that the last reported verification attempt failed.

            - `check: "bucket_settings" or "deletion_policy" or "encryption" or 8 more`

              Which check failed, such as `label_mismatch` or `grant_mismatch`. Anthropic may add values.

            - `message: string`

              What failed and, where you can fix it, what to change.

            - `role: "ingest" or "maintenance" or "media_erasure" or 2 more or null`

              On a check about one of the accounts that Anthropic uses to reach the bucket, that account's kind of access, such as `ingest`. `null` on any other check. Anthropic may add values.

        - `BetaGoogleManagedProjectStorageRegionSuspended object`

          Anthropic has withdrawn or paused its approval of customer-owned storage for this project, so the region does not apply the control.

          - `type: "suspended"`

            default: suspended

          - `effective_bucket: BetaGoogleManagedProjectEffectiveBucket or null`

            The bucket that the region applies now. While a replacement bucket is `pending` or `failed`, this is the previous bucket. `null` when the region applies no bucket.

  - `updated_at: string`

    When an update last changed a control, or a region's status last changed, in RFC 3339 format. A region that starts or stops reading `suspended`, a change to `last_checked_at` alone, and the removal of a retired entry do not count.

    format: date-time

#### Example

```bash
curl https://api.anthropic.com/v1/organizations/providers/google/projects/$PROJECT_NUMBER/data_controls \
    -H 'anthropic-version: 2026-10-21' \
    -H 'anthropic-beta: google-managed-data-controls-2026-09-01' \
    -H "Authorization: Bearer $ANTHROPIC_API_KEY"
```

##### Response (200)

```json
{
  "cmek": {
    "retired_keys": [
      {
        "expires_at": "2019-12-27T18:11:19.117Z",
        "external_key_id": "ekey_01SDCCSbTxrXDpWc1phhtcfK",
        "region": "us"
      }
    ],
    "type": "disabled"
  },
  "project_number": "123456789012",
  "storage": {
    "retired_buckets": [
      {
        "bucket_name": "bucket_name",
        "expires_at": "2019-12-27T18:11:19.117Z",
        "project_number": "project_number",
        "region": "us"
      }
    ],
    "type": "disabled"
  },
  "type": "google_managed_project_data_controls",
  "updated_at": "2019-12-27T18:11:19.117Z"
}
```

### Update Google-Managed Project Data Controls

**POST** `/v1/organizations/providers/google/projects/{project_number}/data_controls`

Turn a control on or off, or change the key or bucket set for a region. Controls and regions that you leave out stay as they are.

Your organization must have proved that it owns the project. Only one organization at a time can have controls turned on for a project.

**Requires a credential that identifies a user or a service account**: an OAuth access token with the `org:admin` scope, or an organization-scoped API key that belongs to a user or service account whose organization role can update these controls. The `admin`, `owner` and `primary_owner` roles can. An Admin API key gets a `403` error.

#### Path parameters

- `project_number: string`

  The Google Cloud project's number, such as `123456789012`, not its project ID.

#### Headers

- `"anthropic-version": optional string`

  The version of the Claude API you want to use.

  Read more about versioning and our version history [here](https://platform.claude.com/docs/en/api/versioning?sdk=http).

- `"anthropic-beta": array of AnthropicBeta`

  This endpoint is in beta: requests must send `google-managed-data-controls-2026-09-01` in this header.

  - `string`

  - `"computer-use-2024-10-22"`

  - `"computer-use-2025-01-24"`

  - `"output-128k-2025-02-19"`

  - `"mcp-client-2025-04-04"`

  - `"mcp-client-2025-11-20"`

  - `"dev-full-thinking-2025-05-14"`

  - `"interleaved-thinking-2025-05-14"`

  - `"code-execution-2025-05-22"`

  - `"context-1m-2025-08-07"`

  - `"context-management-2025-06-27"`

  - `"model-context-window-exceeded-2025-08-26"`

  - `"fast-mode-2026-02-01"`

  - `"output-300k-2026-03-24"`

  - `"user-profiles-2026-03-24"`

  - `"user-profiles-2026-08-18"`

  - `"user-profiles-2026-09-04"`

  - `"advisor-tool-2026-03-01"`

  - `"managed-agents-2026-04-01"`

  - `"dreaming-2026-04-21"`

  - `"thinking-token-count-2026-05-13"`

  - `"server-side-fallback-2026-06-01"`

  - `"server-side-fallback-2026-07-01"`

  - `"fallback-credit-2026-06-01"`

  - `"fallback-credit-2026-07-01"`

  - `"agent-memory-2026-07-22"`

  - `"mid-conversation-tool-changes-2026-07-01"`

  - `"compact-2026-01-12"`

  - `"computer-use-2025-11-24"`

  - `"mcp-tunnels-2026-06-22"`

  - `"structured-outputs-2025-11-13"`

  - `"task-budgets-2026-03-13"`

  - `"thinking-display-updates-2026-08-18"`

  - `"mid-conversation-output-config-2026-07-01"`

  - `"thinking-binding-controls-2026-08-01"`

  - `"mid-conversation-system-clear-at-2026-08-21"`

  - `"compact-2026-09-04"`

  - `"inline-tools-2026-09-15"`

  - `"mcp-client-2026-09-15"`

  - `"ce-plugins-2026-09-01"`

  - `"spend-limit-reads-2026-09-26"`

  - `"telemetry-destinations-2026-08-11"`

  - `"webhooks-2026-10-07"`

  - `"admin-user-sign-out-2026-10-08"`

  - `"message-threads-2026-08-12"`

  - `"analytics-usage-cost-2026-08-24"`

  - `"experimental-claude-tag-2026-10-21"`

  - `"admin-ip-allowlist-2026-10-22"`

  - `"ce-claude-code-managed-settings-2026-10-06"`

  - `"ce-connectors-2026-09-16"`

  - `"ce-project-tags-2026-10-09"`

  - `"efs-2026-10-01"`

  - `"google-managed-data-controls-2026-09-01"`

  - `"mcp-client-2026-11-21"`

  - `"platform-efs-attestation-2026-11-05"`

  - `"resumption-2026-10-08"`

  - `"thinking-display-titles-2026-12-01"`

  - `"user-profiles-billing-2026-10-01"`

#### Body parameters

- `cmek: optional BetaGoogleManagedProjectCMEKControlParams`

  The customer-managed encryption key control. Leave it out to keep the control as it is. Send `cmek`, `storage`, or both.

  - `BetaGoogleManagedProjectCMEKDisabledParams object`

    Turns the control off and removes every region's key.

    - `type: "disabled"`

  - `BetaGoogleManagedProjectCMEKEnabledParams object`

    Turns the control on, or changes its keys while it is on.

    - `type: "enabled"`

    - `external_key_ids: optional map[string]`

      The External Key to use in each region, keyed by region code, such as `us` or `eu`. An External Key ID (`ekey_...`) sets that region's key, `null` removes it, and a region you leave out keeps its key. While the control is on, at least one region must have a key.

- `storage: optional BetaGoogleManagedProjectStorageControlParams`

  The customer-owned storage control. Leave it out to keep the control as it is. Send `cmek`, `storage`, or both.

  - `BetaGoogleManagedProjectStorageDisabledParams object`

    Turns the control off and removes every region's bucket.

    - `type: "disabled"`

  - `BetaGoogleManagedProjectStorageEnabledParams object`

    Turns the control on, or changes its buckets while it is on.

    - `type: "enabled"`

    - `buckets: optional map[BetaGoogleManagedProjectBucketReference]`

      The bucket to use in each region, keyed by region code, such as `us` or `eu`. An object with `project_number` and `bucket_name` sets that region's bucket, `null` removes it, and a region you leave out keeps its bucket. A bucket can serve only one region. While the control is on, at least one region must have a bucket.

      - `bucket_name: string`

        The bucket's Cloud Storage name.

      - `project_number: string`

        The number of the Google Cloud project that holds the bucket, in decimal.

#### Returns

- `BetaGoogleManagedProjectDataControls object`

  A Google Cloud project's encryption key and storage bucket settings for Claude on Google Cloud's Agent Platform. Your organization has one of these objects for each Google Cloud project that it has proved it owns. You can read and update it, but not create or delete it. Keys and buckets are set for each region. A request's region depends on the Google endpoint it is sent to: `us` is the US multi-region endpoint and the regional endpoint of every location whose name starts with `us-`, `eu` is the EU multi-region endpoint and the regional endpoint of every location whose name starts with `europe-`, `sg` is the `asia-southeast1` regional endpoint, and `global` is the global endpoint, wherever Google serves the request. Anthropic may add regions.

  - `type: "google_managed_project_data_controls"`

    Object type. Always `google_managed_project_data_controls`.

    default: google_managed_project_data_controls

  - `cmek: BetaGoogleManagedProjectCMEKControl`

    The customer-managed encryption key control: the key in your Google Cloud KMS that is set for each region. It covers the project's requests that name no user profile, or a user profile that has no key of its own for the project.

    - `BetaGoogleManagedProjectCMEKDisabled object`

      The control is off and has no keys.

      - `type: "disabled"`

        default: disabled

      - `retired_keys: array of BetaGoogleManagedProjectRetiredKey`

        Keys that a region has retired, earliest `expires_at` first.

        - `expires_at: string`

          When this entry is removed, in RFC 3339 format.

          format: date-time

        - `external_key_id: string`

          The ID of the retired External Key (`ekey_...`).

        - `region: string`

          The code of the region that retired the key.

    - `BetaGoogleManagedProjectCMEKEnabled object`

      The control is on and has a key for at least one region.

      - `type: "enabled"`

        default: enabled

      - `external_key_ids: map[string]`

        The ID of the External Key configured for each region (`ekey_...`), keyed by region code. A region with no key is left out.

      - `retired_keys: array of BetaGoogleManagedProjectRetiredKey`

        Keys that a region has retired, earliest `expires_at` first.

        - `expires_at: string`

          When this entry is removed, in RFC 3339 format.

          format: date-time

        - `external_key_id: string`

          The ID of the retired External Key (`ekey_...`).

        - `region: string`

          The code of the region that retired the key.

      - `status: map[BetaGoogleManagedProjectCMEKRegionStatus]`

        Each region's status for the control, keyed by region code. A region that your organization is not offered may have no entry, and Anthropic may add regions.

        - `BetaGoogleManagedProjectCMEKRegionNotConfigured object`

          No key is set for this region.

          - `type: "not_configured"`

            default: not_configured

          - `effective_external_key_id: string or null`

            The ID of the External Key that the region applies now (`ekey_...`). While a replacement key is `pending` or `failed`, this is the previous key. `null` when the region applies no key.

        - `BetaGoogleManagedProjectCMEKRegionPending object`

          The region is validating the configured key, or the key has passed validation and the region has not started to apply it.

          - `type: "pending"`

            default: pending

          - `effective_external_key_id: string or null`

            The ID of the External Key that the region applies now (`ekey_...`). While a replacement key is `pending` or `failed`, this is the previous key. `null` when the region applies no key.

          - `error: string or null`

            Why the latest validation attempt failed. `null` when no attempt has failed.

        - `BetaGoogleManagedProjectCMEKRegionActive object`

          The configured key passed validation, and the region applies it.

          - `type: "active"`

            default: active

          - `effective_external_key_id: string or null`

            The ID of the External Key that the region applies now (`ekey_...`). While a replacement key is `pending` or `failed`, this is the previous key. `null` when the region applies no key.

          - `error: string or null`

            Why Google Cloud KMS refused the region's latest use of the key. `null` when the region has no refusal to report. A `null` does not mean that the key works.

          - `last_checked_at: string or null`

            When the region last got a successful answer from Google Cloud KMS for the key, in RFC 3339 format. `null` when it has none to report.

            format: date-time

          - `validated_at: string`

            When the status last became `active`, in RFC 3339 format.

            format: date-time

        - `BetaGoogleManagedProjectCMEKRegionFailed object`

          The region stopped retrying validation before the configured key passed. To restart validation, send the region a key again. It can be the same key.

          - `type: "failed"`

            default: failed

          - `effective_external_key_id: string or null`

            The ID of the External Key that the region applies now (`ekey_...`). While a replacement key is `pending` or `failed`, this is the previous key. `null` when the region applies no key.

          - `error: string`

            Why the region cannot use the configured key.

        - `BetaGoogleManagedProjectCMEKRegionSuspended object`

          Anthropic has withdrawn or paused its approval of customer-managed keys for this project, so the region does not apply the control.

          - `type: "suspended"`

            default: suspended

          - `effective_external_key_id: string or null`

            The ID of the External Key that the region applies now (`ekey_...`). While a replacement key is `pending` or `failed`, this is the previous key. `null` when the region applies no key.

  - `project_number: string`

    The number of the Google Cloud project that these controls belong to, in decimal.

  - `storage: BetaGoogleManagedProjectStorageControl`

    The customer-owned storage control: your Cloud Storage bucket that is set for each region. It covers the project's requests that name no user profile, or a user profile that has no bucket of its own for the project.

    - `BetaGoogleManagedProjectStorageDisabled object`

      The control is off and has no buckets.

      - `type: "disabled"`

        default: disabled

      - `retired_buckets: array of BetaGoogleManagedProjectRetiredBucket`

        Buckets that a region has retired, earliest `expires_at` first.

        - `bucket_name: string`

          The bucket's Cloud Storage name.

        - `expires_at: string`

          When this entry is removed, in RFC 3339 format.

          format: date-time

        - `project_number: string`

          The number of the Google Cloud project that holds the bucket, in decimal.

        - `region: string`

          The code of the region that retired the bucket.

    - `BetaGoogleManagedProjectStorageEnabled object`

      The control is on and has a bucket for at least one region.

      - `type: "enabled"`

        default: enabled

      - `buckets: map[BetaGoogleManagedProjectStorageBucket]`

        The bucket configured for each region, keyed by region code. A region with no bucket is left out.

        - `bucket_name: string`

          The bucket's Cloud Storage name.

        - `kms_key_name: string or null`

          The resource name of the Cloud KMS key that the bucket encrypts objects under by default. `null` until the region has confirmed the bucket, and when the bucket has no default key.

        - `location: string or null`

          The bucket's location, as Cloud Storage reports it. `null` until the region has confirmed the bucket.

        - `project_id: string or null`

          The ID of the project that holds the bucket. `null` until the region has confirmed the bucket.

        - `project_number: string`

          The number of the Google Cloud project that holds the bucket, in decimal.

      - `retired_buckets: array of BetaGoogleManagedProjectRetiredBucket`

        Buckets that a region has retired, earliest `expires_at` first.

        - `bucket_name: string`

          The bucket's Cloud Storage name.

        - `expires_at: string`

          When this entry is removed, in RFC 3339 format.

          format: date-time

        - `project_number: string`

          The number of the Google Cloud project that holds the bucket, in decimal.

        - `region: string`

          The code of the region that retired the bucket.

      - `status: map[BetaGoogleManagedProjectStorageRegionStatus]`

        Each region's status for the control, keyed by region code. A region that your organization is not offered may have no entry, and Anthropic may add regions.

        - `BetaGoogleManagedProjectStorageRegionNotConfigured object`

          No bucket is set for this region.

          - `type: "not_configured"`

            default: not_configured

          - `effective_bucket: BetaGoogleManagedProjectEffectiveBucket or null`

            The bucket that the region applies now. While a replacement bucket is `pending` or `failed`, this is the previous bucket. `null` when the region applies no bucket.

            - `bucket_name: string`

              The bucket's Cloud Storage name.

            - `project_number: string`

              The number of the Google Cloud project that holds the bucket, in decimal.

        - `BetaGoogleManagedProjectStorageRegionPending object`

          The region is verifying the configured bucket.

          - `type: "pending"`

            default: pending

          - `effective_bucket: BetaGoogleManagedProjectEffectiveBucket or null`

            The bucket that the region applies now. While a replacement bucket is `pending` or `failed`, this is the previous bucket. `null` when the region applies no bucket.

          - `failed_checks: array of BetaGoogleManagedProjectStorageFailedCheck`

            The checks that the latest reported verification attempt failed. Empty when none has failed.

            - `check: "bucket_settings" or "deletion_policy" or "encryption" or 8 more`

              Which check failed, such as `label_mismatch` or `grant_mismatch`. Anthropic may add values.

              - `"bucket_settings"`

              - `"deletion_policy"`

              - `"encryption"`

              - `"grant_mismatch"`

              - `"kms_key_refused"`

              - `"label_mismatch"`

              - `"lifecycle_rules"`

              - `"location_mismatch"`

              - `"probe_failed"`

              - `"project_not_verified"`

              - `"versioning"`

            - `message: string`

              What failed and, where you can fix it, what to change.

            - `role: "ingest" or "maintenance" or "media_erasure" or 2 more or null`

              On a check about one of the accounts that Anthropic uses to reach the bucket, that account's kind of access, such as `ingest`. `null` on any other check. Anthropic may add values.

              - `"ingest"`

              - `"maintenance"`

              - `"media_erasure"`

              - `"read"`

              - `"verify"`

        - `BetaGoogleManagedProjectStorageRegionActive object`

          The configured bucket passed verification, and the region applies it.

          - `type: "active"`

            default: active

          - `effective_bucket: BetaGoogleManagedProjectEffectiveBucket or null`

            The bucket that the region applies now. While a replacement bucket is `pending` or `failed`, this is the previous bucket. `null` when the region applies no bucket.

          - `failed_checks: array of BetaGoogleManagedProjectStorageFailedCheck`

            The checks that the latest reported daily verification failed. Empty when it passed.

            - `check: "bucket_settings" or "deletion_policy" or "encryption" or 8 more`

              Which check failed, such as `label_mismatch` or `grant_mismatch`. Anthropic may add values.

            - `message: string`

              What failed and, where you can fix it, what to change.

            - `role: "ingest" or "maintenance" or "media_erasure" or 2 more or null`

              On a check about one of the accounts that Anthropic uses to reach the bucket, that account's kind of access, such as `ingest`. `null` on any other check. Anthropic may add values.

          - `validated_at: string`

            When the status last became `active`, in RFC 3339 format.

            format: date-time

        - `BetaGoogleManagedProjectStorageRegionFailed object`

          The region stopped retrying verification before the configured bucket passed. To restart verification, send the region a bucket again. It can be the same bucket.

          - `type: "failed"`

            default: failed

          - `effective_bucket: BetaGoogleManagedProjectEffectiveBucket or null`

            The bucket that the region applies now. While a replacement bucket is `pending` or `failed`, this is the previous bucket. `null` when the region applies no bucket.

          - `failed_checks: array of BetaGoogleManagedProjectStorageFailedCheck`

            The checks that the last reported verification attempt failed.

            - `check: "bucket_settings" or "deletion_policy" or "encryption" or 8 more`

              Which check failed, such as `label_mismatch` or `grant_mismatch`. Anthropic may add values.

            - `message: string`

              What failed and, where you can fix it, what to change.

            - `role: "ingest" or "maintenance" or "media_erasure" or 2 more or null`

              On a check about one of the accounts that Anthropic uses to reach the bucket, that account's kind of access, such as `ingest`. `null` on any other check. Anthropic may add values.

        - `BetaGoogleManagedProjectStorageRegionSuspended object`

          Anthropic has withdrawn or paused its approval of customer-owned storage for this project, so the region does not apply the control.

          - `type: "suspended"`

            default: suspended

          - `effective_bucket: BetaGoogleManagedProjectEffectiveBucket or null`

            The bucket that the region applies now. While a replacement bucket is `pending` or `failed`, this is the previous bucket. `null` when the region applies no bucket.

  - `updated_at: string`

    When an update last changed a control, or a region's status last changed, in RFC 3339 format. A region that starts or stops reading `suspended`, a change to `last_checked_at` alone, and the removal of a retired entry do not count.

    format: date-time

#### Errors

Any method can also return the general [HTTP errors](https://platform.claude.com/docs/en/api/errors?sdk=http).

Each code below is the value of `error.details.error_code` in the response body.

- `cmek_not_approved` (HTTP status 400)

  Anthropic has not approved customer-managed encryption keys for the organization, project or user profile this request applies to, or has paused or withdrawn its approval. If you did not expect this, contact Anthropic.

- `external_key_not_found` (HTTP status 400)

  The organization has no active External Key with this ID. The message names the field.

- `external_key_provider_mismatch` (HTTP status 400)

  The External Key is held by a key management service that this endpoint does not take. The message names the field and the service it takes.

- `gcp_project_not_verified` (HTTP status 400)

  The organization has not proved that it owns the Google Cloud project that holds the key or bucket. The message names the field.

- `key_profile_mismatch` (HTTP status 400)

  After this request, the External Key and the Workspace would not have the same user profile. A key and its Workspace must have the same user profile, or both have none.

- `organization_not_eligible` (HTTP status 400)

  The feature isn't offered to this organization. The error's `message` names the kind of organization or, when it names none, says to contact your Anthropic account team.

- `region_not_supported` (HTTP status 400)

  The request names a region code that the control does not take from this organization. The message names the field.

- `storage_not_approved` (HTTP status 400)

  Anthropic has not approved keeping data in a customer-owned storage bucket for the organization, project or user profile this request applies to, or has paused or withdrawn its approval. If you did not expect this, contact Anthropic.

- `sandbox_egress_restricted` (HTTP status 403)

  The request came from a Claude sandbox with restricted network access, which is not allowed to make this request. Send it from outside the sandbox, or from a sandbox with unrestricted network access.

- `gcp_project_controlled_by_another_organization` (HTTP status 409)

  Another organization has data controls turned on for this Google Cloud project, or turned them off recently. The message says how long to wait.

- `storage_in_use` (HTTP status 409)

  The bucket is already in use, or was in use recently. Name a different bucket.

- `authorization_check_unavailable` (HTTP status 503)

  One of the organization's approvals from Anthropic could not be read right now, so nothing was done. Retry, after the `Retry-After` delay if the response gives one.

#### Example

```bash
curl https://api.anthropic.com/v1/organizations/providers/google/projects/$PROJECT_NUMBER/data_controls \
    -H 'Content-Type: application/json' \
    -H 'anthropic-version: 2026-10-21' \
    -H 'anthropic-beta: google-managed-data-controls-2026-09-01' \
    -H "Authorization: Bearer $ANTHROPIC_API_KEY" \
    -d '{}'
```

##### Response (200)

```json
{
  "cmek": {
    "retired_keys": [
      {
        "expires_at": "2019-12-27T18:11:19.117Z",
        "external_key_id": "ekey_01SDCCSbTxrXDpWc1phhtcfK",
        "region": "us"
      }
    ],
    "type": "disabled"
  },
  "project_number": "123456789012",
  "storage": {
    "retired_buckets": [
      {
        "bucket_name": "bucket_name",
        "expires_at": "2019-12-27T18:11:19.117Z",
        "project_number": "project_number",
        "region": "us"
      }
    ],
    "type": "disabled"
  },
  "type": "google_managed_project_data_controls",
  "updated_at": "2019-12-27T18:11:19.117Z"
}
```