---
title: Increase Requests
url: https://platform.claude.com/docs/en/api/beta/organization/spend_limits/increase_requests
---

# Increase Requests

## List Spend Limit Increase Requests

**GET** `/v1/organizations/spend_limit_increase_requests`

List spend limit increase requests, most recent first.

Pending requests include a live `spend_summary` for the requester.
Requests whose requester is no longer a member are excluded.

### Query parameters

- `"actor_ids[]": optional array of string`

  Filter by requester, as `user_...` tagged IDs.

- `limit: optional number`

  default: 20, minimum: 1, maximum: 1000

- `page: optional string`

  Opaque cursor from a previous response's `next_page`.

- `"status[]": optional array of BetaSpendLimitIncreaseRequestStatus`

  Filter by status. Omit to return all.

  - `"approved"`

  - `"denied"`

  - `"pending"`

### Headers

- `"anthropic-version": optional string`

  The version of the Claude API you want to use.

  Read more about versioning and our version history [here](https://platform.claude.com/docs/en/api/versioning?sdk=http).

### Returns

- `data: array of BetaSpendLimitIncreaseRequest`

  - `type: "spend_limit_increase_request"`

    default: spend_limit_increase_request

  - `id: string`

  - `actor: BetaSpendLimitIncreaseRequestActor`

    Who submitted the increase request.

    - `BetaSpendLimitUserActor object`

      A user within the organization. `name` and `email_address` are
      null when the underlying account is unavailable or has been deleted;
      `deleted` is true only for deleted accounts.

      - `type: "user_actor"`

        Actor type. Always `user_actor`.

        default: user_actor

      - `deleted: boolean`

        True only when the underlying account has been deleted.

        default: false

      - `email_address: string or null`

        The user's email address. Null when the account is unavailable or has been deleted.

      - `name: string or null`

        The user's current display name. Null when the account is unavailable, has been deleted, or has no name set.

      - `user_id: string`

        Tagged ID of the user.

    - `BetaSpendLimitScopedAPIKeyActor object`

      A scoped Admin API key acting on behalf of the organization.

      - `type: "scoped_api_key_actor"`

        default: scoped_api_key_actor

      - `scoped_api_key_id: string`

  - `created_at: string`

    format: date-time

  - `period: BetaSpendLimitPeriod`

    - `"daily"`

    - `"monthly"`

    - `"weekly"`

  - `resolution: BetaSpendLimitIncreaseRequestResolution or null`

    How the request was resolved, or `null` while it is pending.

    - `BetaSpendLimitIncreaseRequestDecisionResolution object`

      The request was resolved in some way other than automatic approval: an
      approve or deny call to this API, an admin's action in claude.ai, or an
      action by Anthropic.

      - `type: "decision"`

        Always `decision` for this variant.

        default: decision

    - `BetaSpendLimitIncreaseRequestAutoApprovalResolution object`

      The request was approved automatically under the organization's
      auto-approval setting. The member's per-user limit for the request's
      `period` was raised by a fixed amount for the rest of that period. While
      the raise is in place, that limit's `auto_raise` field says when it
      expires.

      - `type: "auto_approval"`

        Always `auto_approval` for this variant.

        default: auto_approval

      - `amount: string`

        The per-user limit the approval set, as a non-negative integer decimal string in the minor unit of `currency`.

      - `currency: string`

        ISO 4217 code of the currency of `amount` and `increase_amount`.

      - `increase_amount: string`

        What the approval added to the limit that stopped the member, as a non-negative integer decimal string in the minor unit of `currency`.

  - `resolved_at: string or null`

    format: date-time

  - `resolved_by: BetaSpendLimitIncreaseRequestResolvedBy or null`

    Who approved or denied the increase request.

    - `BetaSpendLimitUserActor object`

      A user within the organization. `name` and `email_address` are
      null when the underlying account is unavailable or has been deleted;
      `deleted` is true only for deleted accounts.

    - `BetaSpendLimitScopedAPIKeyActor object`

      A scoped Admin API key acting on behalf of the organization.

  - `spend_summary: BetaSpendSummary or null`

    Per-member effective-limit report row (`GET /spend_limits/effective`).

    - `actor: BetaSpendLimitUserActor or BetaSpendLimitScopedAPIKeyActor`

      - `BetaSpendLimitUserActor object`

        A user within the organization. `name` and `email_address` are
        null when the underlying account is unavailable or has been deleted;
        `deleted` is true only for deleted accounts.

      - `BetaSpendLimitScopedAPIKeyActor object`

        A scoped Admin API key acting on behalf of the organization.

    - `amount: string or null`

      Effective limit amount as a non-negative integer decimal string in the minor unit of `currency` (cents for USD). `null` means no limit applies for this row's `period` — each period resolves independently, so another period may still cap this member.

    - `auto_raise: BetaSpendLimitAutoRaise or null`

      The `auto_raise` of the limit that `spend_limit_id` identifies: `null` unless `source` is the member's own per-user limit (type `user`) and that limit has an automatic raise.

      - `expires_at: string`

        RFC 3339 datetime at which the raise expires: the start of the limit's next period. The limit keeps the raised amount until Anthropic reverts it some time later, so this can be in the past.

        format: date-time

      - `reverts_to: BetaSpendLimitAutoRaiseRevertsTo`

        What the revert does: restore the member's earlier per-user amount, or remove this limit so an inherited one applies again.

        - `BetaSpendLimitAutoRaiseRevertsToAmount object`

          The member had a per-user limit before the raise. The revert restores
          this amount.

          - `type: "amount"`

            Always `amount` for this variant.

            default: amount

          - `amount: string`

            The per-user limit the member had before the raise, as a non-negative integer decimal string in the minor unit of the limit's `currency`.

        - `BetaSpendLimitAutoRaiseRevertsToInherited object`

          The member had no per-user limit for this period before the raise. The
          revert removes this limit, and any inherited limit applies again.

          - `type: "inherited"`

            Always `inherited` for this variant.

            default: inherited

      - `spend_limit_increase_request_id: string`

        Tagged ID (`slir_...`) of the spend-limit increase request whose automatic approval set this limit.

    - `currency: string`

      ISO 4217 code of the organization's billing currency; the unit for `amount` and `period_to_date_spend`.

    - `period: BetaSpendLimitPeriod`

      Period this row's effective limit and spend are reported for.

    - `period_to_date_spend: string`

      The member's spend so far in the current period, as a non-negative decimal string in the minor unit of `currency` (cents for USD). May carry fractional minor units up to three decimal places (e.g. `"12050.5"`) — metered usage is not rounded to whole cents. Reads as `"0"` when the spend reading is temporarily unavailable.

    - `scope: BetaSpendLimitUserScope or BetaSpendLimitSeatTierScope or BetaSpendLimitRBACGroupScope or 4 more`

      - `BetaSpendLimitUserScope object`

        Scope selecting a single member of the organization.

        - `type: "user"`

          Scope type. Always `user` for this scope.

          default: user

        - `user_id: string`

          Tagged ID of the member the spend limit applies to.

      - `BetaSpendLimitSeatTierScope object`

        - `type: "seat_tier"`

          default: seat_tier

        - `seat_tier: string`

      - `BetaSpendLimitRBACGroupScope object`

        - `type: "rbac_group"`

          default: rbac_group

        - `rbac_group_id: string`

      - `BetaSpendLimitOrganizationServiceScope object`

        - `type: "organization_service"`

          default: organization_service

        - `service: string`

      - `BetaSpendLimitOrganizationScope object`

        - `type: "organization"`

          default: organization

      - `BetaSpendLimitWorkspaceScope object`

        Scope selecting one workspace of a Claude Console organization.

        - `type: "workspace"`

          Scope type. Always `workspace` for this scope.

          default: workspace

        - `workspace_id: string`

          Tagged ID of the workspace the spend limit applies to.

      - `BetaSpendLimitUsageTierScope object`

        Scope of the monthly spend cap Anthropic sets for a Claude Console
        organization from its usage tier, or a higher cap Anthropic granted the
        organization. Read-only; its `created_at` and `updated_at` are the
        organization's creation time, so `amount` can change while `updated_at` stays
        the same.

        - `type: "usage_tier"`

          Scope type. Always `usage_tier` for this scope.

          default: usage_tier

    - `source: BetaSpendLimitUserScope or BetaSpendLimitSeatTierScope or BetaSpendLimitRBACGroupScope or 4 more`

      - `BetaSpendLimitUserScope object`

        Scope selecting a single member of the organization.

      - `BetaSpendLimitSeatTierScope object`

      - `BetaSpendLimitRBACGroupScope object`

      - `BetaSpendLimitOrganizationServiceScope object`

      - `BetaSpendLimitOrganizationScope object`

      - `BetaSpendLimitWorkspaceScope object`

        Scope selecting one workspace of a Claude Console organization.

      - `BetaSpendLimitUsageTierScope object`

        Scope of the monthly spend cap Anthropic sets for a Claude Console
        organization from its usage tier, or a higher cap Anthropic granted the
        organization. Read-only; its `created_at` and `updated_at` are the
        organization's creation time, so `amount` can change while `updated_at` stays
        the same.

    - `spend_limit_id: string`

  - `status: BetaSpendLimitIncreaseRequestStatus`

    - `"approved"`

    - `"denied"`

    - `"pending"`

- `next_page: string or null`

### Example

```bash
curl https://api.anthropic.com/v1/organizations/spend_limit_increase_requests \
    -H 'anthropic-version: 2026-10-21' \
    -H "Authorization: Bearer $ANTHROPIC_API_KEY"
```

#### Response (200)

```json
{
  "data": [
    {
      "id": "id",
      "actor": {
        "deleted": true,
        "email_address": "email_address",
        "name": "name",
        "type": "user_actor",
        "user_id": "user_01WxYzAbCdEfGhJkMnPqRsTu"
      },
      "created_at": "2019-12-27T18:11:19.117Z",
      "period": "daily",
      "resolution": {
        "type": "decision"
      },
      "resolved_at": "2019-12-27T18:11:19.117Z",
      "resolved_by": {
        "deleted": true,
        "email_address": "email_address",
        "name": "name",
        "type": "user_actor",
        "user_id": "user_01WxYzAbCdEfGhJkMnPqRsTu"
      },
      "spend_summary": {
        "actor": {
          "deleted": true,
          "email_address": "email_address",
          "name": "name",
          "type": "user_actor",
          "user_id": "user_01WxYzAbCdEfGhJkMnPqRsTu"
        },
        "amount": "50000",
        "auto_raise": {
          "expires_at": "2019-12-27T18:11:19.117Z",
          "reverts_to": {
            "amount": "50000",
            "type": "amount"
          },
          "spend_limit_increase_request_id": "spend_limit_increase_request_id"
        },
        "currency": "USD",
        "period": "daily",
        "period_to_date_spend": "12050.5",
        "scope": {
          "type": "user",
          "user_id": "user_01WxYzAbCdEfGhJkMnPqRsTu"
        },
        "source": {
          "type": "user",
          "user_id": "user_01WxYzAbCdEfGhJkMnPqRsTu"
        },
        "spend_limit_id": "spend_limit_id"
      },
      "status": "approved",
      "type": "spend_limit_increase_request"
    }
  ],
  "next_page": "next_page"
}
```

## Get Spend Limit Increase Request

**GET** `/v1/organizations/spend_limit_increase_requests/{spend_limit_increase_request_id}`

Retrieve a spend limit increase request.

While `pending`, the response includes a live `spend_summary` for the
requester at the request's period.

### Path parameters

- `spend_limit_increase_request_id: string`

  ID of the spend limit increase request.

### Headers

- `"anthropic-version": optional string`

  The version of the Claude API you want to use.

  Read more about versioning and our version history [here](https://platform.claude.com/docs/en/api/versioning?sdk=http).

### Returns

- `BetaSpendLimitIncreaseRequest object`

  - `type: "spend_limit_increase_request"`

    default: spend_limit_increase_request

  - `id: string`

  - `actor: BetaSpendLimitIncreaseRequestActor`

    Who submitted the increase request.

    - `BetaSpendLimitUserActor object`

      A user within the organization. `name` and `email_address` are
      null when the underlying account is unavailable or has been deleted;
      `deleted` is true only for deleted accounts.

      - `type: "user_actor"`

        Actor type. Always `user_actor`.

        default: user_actor

      - `deleted: boolean`

        True only when the underlying account has been deleted.

        default: false

      - `email_address: string or null`

        The user's email address. Null when the account is unavailable or has been deleted.

      - `name: string or null`

        The user's current display name. Null when the account is unavailable, has been deleted, or has no name set.

      - `user_id: string`

        Tagged ID of the user.

    - `BetaSpendLimitScopedAPIKeyActor object`

      A scoped Admin API key acting on behalf of the organization.

      - `type: "scoped_api_key_actor"`

        default: scoped_api_key_actor

      - `scoped_api_key_id: string`

  - `created_at: string`

    format: date-time

  - `period: BetaSpendLimitPeriod`

    - `"daily"`

    - `"monthly"`

    - `"weekly"`

  - `resolution: BetaSpendLimitIncreaseRequestResolution or null`

    How the request was resolved, or `null` while it is pending.

    - `BetaSpendLimitIncreaseRequestDecisionResolution object`

      The request was resolved in some way other than automatic approval: an
      approve or deny call to this API, an admin's action in claude.ai, or an
      action by Anthropic.

      - `type: "decision"`

        Always `decision` for this variant.

        default: decision

    - `BetaSpendLimitIncreaseRequestAutoApprovalResolution object`

      The request was approved automatically under the organization's
      auto-approval setting. The member's per-user limit for the request's
      `period` was raised by a fixed amount for the rest of that period. While
      the raise is in place, that limit's `auto_raise` field says when it
      expires.

      - `type: "auto_approval"`

        Always `auto_approval` for this variant.

        default: auto_approval

      - `amount: string`

        The per-user limit the approval set, as a non-negative integer decimal string in the minor unit of `currency`.

      - `currency: string`

        ISO 4217 code of the currency of `amount` and `increase_amount`.

      - `increase_amount: string`

        What the approval added to the limit that stopped the member, as a non-negative integer decimal string in the minor unit of `currency`.

  - `resolved_at: string or null`

    format: date-time

  - `resolved_by: BetaSpendLimitIncreaseRequestResolvedBy or null`

    Who approved or denied the increase request.

    - `BetaSpendLimitUserActor object`

      A user within the organization. `name` and `email_address` are
      null when the underlying account is unavailable or has been deleted;
      `deleted` is true only for deleted accounts.

    - `BetaSpendLimitScopedAPIKeyActor object`

      A scoped Admin API key acting on behalf of the organization.

  - `spend_summary: BetaSpendSummary or null`

    Per-member effective-limit report row (`GET /spend_limits/effective`).

    - `actor: BetaSpendLimitUserActor or BetaSpendLimitScopedAPIKeyActor`

      - `BetaSpendLimitUserActor object`

        A user within the organization. `name` and `email_address` are
        null when the underlying account is unavailable or has been deleted;
        `deleted` is true only for deleted accounts.

      - `BetaSpendLimitScopedAPIKeyActor object`

        A scoped Admin API key acting on behalf of the organization.

    - `amount: string or null`

      Effective limit amount as a non-negative integer decimal string in the minor unit of `currency` (cents for USD). `null` means no limit applies for this row's `period` — each period resolves independently, so another period may still cap this member.

    - `auto_raise: BetaSpendLimitAutoRaise or null`

      The `auto_raise` of the limit that `spend_limit_id` identifies: `null` unless `source` is the member's own per-user limit (type `user`) and that limit has an automatic raise.

      - `expires_at: string`

        RFC 3339 datetime at which the raise expires: the start of the limit's next period. The limit keeps the raised amount until Anthropic reverts it some time later, so this can be in the past.

        format: date-time

      - `reverts_to: BetaSpendLimitAutoRaiseRevertsTo`

        What the revert does: restore the member's earlier per-user amount, or remove this limit so an inherited one applies again.

        - `BetaSpendLimitAutoRaiseRevertsToAmount object`

          The member had a per-user limit before the raise. The revert restores
          this amount.

          - `type: "amount"`

            Always `amount` for this variant.

            default: amount

          - `amount: string`

            The per-user limit the member had before the raise, as a non-negative integer decimal string in the minor unit of the limit's `currency`.

        - `BetaSpendLimitAutoRaiseRevertsToInherited object`

          The member had no per-user limit for this period before the raise. The
          revert removes this limit, and any inherited limit applies again.

          - `type: "inherited"`

            Always `inherited` for this variant.

            default: inherited

      - `spend_limit_increase_request_id: string`

        Tagged ID (`slir_...`) of the spend-limit increase request whose automatic approval set this limit.

    - `currency: string`

      ISO 4217 code of the organization's billing currency; the unit for `amount` and `period_to_date_spend`.

    - `period: BetaSpendLimitPeriod`

      Period this row's effective limit and spend are reported for.

    - `period_to_date_spend: string`

      The member's spend so far in the current period, as a non-negative decimal string in the minor unit of `currency` (cents for USD). May carry fractional minor units up to three decimal places (e.g. `"12050.5"`) — metered usage is not rounded to whole cents. Reads as `"0"` when the spend reading is temporarily unavailable.

    - `scope: BetaSpendLimitUserScope or BetaSpendLimitSeatTierScope or BetaSpendLimitRBACGroupScope or 4 more`

      - `BetaSpendLimitUserScope object`

        Scope selecting a single member of the organization.

        - `type: "user"`

          Scope type. Always `user` for this scope.

          default: user

        - `user_id: string`

          Tagged ID of the member the spend limit applies to.

      - `BetaSpendLimitSeatTierScope object`

        - `type: "seat_tier"`

          default: seat_tier

        - `seat_tier: string`

      - `BetaSpendLimitRBACGroupScope object`

        - `type: "rbac_group"`

          default: rbac_group

        - `rbac_group_id: string`

      - `BetaSpendLimitOrganizationServiceScope object`

        - `type: "organization_service"`

          default: organization_service

        - `service: string`

      - `BetaSpendLimitOrganizationScope object`

        - `type: "organization"`

          default: organization

      - `BetaSpendLimitWorkspaceScope object`

        Scope selecting one workspace of a Claude Console organization.

        - `type: "workspace"`

          Scope type. Always `workspace` for this scope.

          default: workspace

        - `workspace_id: string`

          Tagged ID of the workspace the spend limit applies to.

      - `BetaSpendLimitUsageTierScope object`

        Scope of the monthly spend cap Anthropic sets for a Claude Console
        organization from its usage tier, or a higher cap Anthropic granted the
        organization. Read-only; its `created_at` and `updated_at` are the
        organization's creation time, so `amount` can change while `updated_at` stays
        the same.

        - `type: "usage_tier"`

          Scope type. Always `usage_tier` for this scope.

          default: usage_tier

    - `source: BetaSpendLimitUserScope or BetaSpendLimitSeatTierScope or BetaSpendLimitRBACGroupScope or 4 more`

      - `BetaSpendLimitUserScope object`

        Scope selecting a single member of the organization.

      - `BetaSpendLimitSeatTierScope object`

      - `BetaSpendLimitRBACGroupScope object`

      - `BetaSpendLimitOrganizationServiceScope object`

      - `BetaSpendLimitOrganizationScope object`

      - `BetaSpendLimitWorkspaceScope object`

        Scope selecting one workspace of a Claude Console organization.

      - `BetaSpendLimitUsageTierScope object`

        Scope of the monthly spend cap Anthropic sets for a Claude Console
        organization from its usage tier, or a higher cap Anthropic granted the
        organization. Read-only; its `created_at` and `updated_at` are the
        organization's creation time, so `amount` can change while `updated_at` stays
        the same.

    - `spend_limit_id: string`

  - `status: BetaSpendLimitIncreaseRequestStatus`

    - `"approved"`

    - `"denied"`

    - `"pending"`

### Example

```bash
curl https://api.anthropic.com/v1/organizations/spend_limit_increase_requests/$SPEND_LIMIT_INCREASE_REQUEST_ID \
    -H 'anthropic-version: 2026-10-21' \
    -H "Authorization: Bearer $ANTHROPIC_API_KEY"
```

#### Response (200)

```json
{
  "id": "id",
  "actor": {
    "deleted": true,
    "email_address": "email_address",
    "name": "name",
    "type": "user_actor",
    "user_id": "user_01WxYzAbCdEfGhJkMnPqRsTu"
  },
  "created_at": "2019-12-27T18:11:19.117Z",
  "period": "daily",
  "resolution": {
    "type": "decision"
  },
  "resolved_at": "2019-12-27T18:11:19.117Z",
  "resolved_by": {
    "deleted": true,
    "email_address": "email_address",
    "name": "name",
    "type": "user_actor",
    "user_id": "user_01WxYzAbCdEfGhJkMnPqRsTu"
  },
  "spend_summary": {
    "actor": {
      "deleted": true,
      "email_address": "email_address",
      "name": "name",
      "type": "user_actor",
      "user_id": "user_01WxYzAbCdEfGhJkMnPqRsTu"
    },
    "amount": "50000",
    "auto_raise": {
      "expires_at": "2019-12-27T18:11:19.117Z",
      "reverts_to": {
        "amount": "50000",
        "type": "amount"
      },
      "spend_limit_increase_request_id": "spend_limit_increase_request_id"
    },
    "currency": "USD",
    "period": "daily",
    "period_to_date_spend": "12050.5",
    "scope": {
      "type": "user",
      "user_id": "user_01WxYzAbCdEfGhJkMnPqRsTu"
    },
    "source": {
      "type": "user",
      "user_id": "user_01WxYzAbCdEfGhJkMnPqRsTu"
    },
    "spend_limit_id": "spend_limit_id"
  },
  "status": "approved",
  "type": "spend_limit_increase_request"
}
```

## Approve Spend Limit Increase Request

**POST** `/v1/organizations/spend_limit_increase_requests/{spend_limit_increase_request_id}/approve`

Approve a pending spend limit increase request.

Writes a per-user spend limit at `amount` for the requester and
transitions the request to `approved`. `period` defaults to the period
the member was blocked on. Anthropic emails the requester unless
`suppress_notification` is set.

### Path parameters

- `spend_limit_increase_request_id: string`

  ID of the spend limit increase request.

### Headers

- `"anthropic-version": optional string`

  The version of the Claude API you want to use.

  Read more about versioning and our version history [here](https://platform.claude.com/docs/en/api/versioning?sdk=http).

### Body parameters

- `amount: string`

  New per-user spend limit as a non-negative integer decimal string (minor units).

- `period: optional BetaSpendLimitPeriod or null`

  - `"daily"`

  - `"monthly"`

  - `"weekly"`

- `suppress_notification: optional boolean`

### Returns

- `type: "spend_limit_increase_request"`

  default: spend_limit_increase_request

- `id: string`

- `actor: BetaSpendLimitIncreaseRequestActor`

  Who submitted the increase request.

  - `BetaSpendLimitUserActor object`

    A user within the organization. `name` and `email_address` are
    null when the underlying account is unavailable or has been deleted;
    `deleted` is true only for deleted accounts.

    - `type: "user_actor"`

      Actor type. Always `user_actor`.

      default: user_actor

    - `deleted: boolean`

      True only when the underlying account has been deleted.

      default: false

    - `email_address: string or null`

      The user's email address. Null when the account is unavailable or has been deleted.

    - `name: string or null`

      The user's current display name. Null when the account is unavailable, has been deleted, or has no name set.

    - `user_id: string`

      Tagged ID of the user.

  - `BetaSpendLimitScopedAPIKeyActor object`

    A scoped Admin API key acting on behalf of the organization.

    - `type: "scoped_api_key_actor"`

      default: scoped_api_key_actor

    - `scoped_api_key_id: string`

- `created_at: string`

  format: date-time

- `period: BetaSpendLimitPeriod`

  - `"daily"`

  - `"monthly"`

  - `"weekly"`

- `resolution: BetaSpendLimitIncreaseRequestResolution or null`

  How the request was resolved, or `null` while it is pending.

  - `BetaSpendLimitIncreaseRequestDecisionResolution object`

    The request was resolved in some way other than automatic approval: an
    approve or deny call to this API, an admin's action in claude.ai, or an
    action by Anthropic.

    - `type: "decision"`

      Always `decision` for this variant.

      default: decision

  - `BetaSpendLimitIncreaseRequestAutoApprovalResolution object`

    The request was approved automatically under the organization's
    auto-approval setting. The member's per-user limit for the request's
    `period` was raised by a fixed amount for the rest of that period. While
    the raise is in place, that limit's `auto_raise` field says when it
    expires.

    - `type: "auto_approval"`

      Always `auto_approval` for this variant.

      default: auto_approval

    - `amount: string`

      The per-user limit the approval set, as a non-negative integer decimal string in the minor unit of `currency`.

    - `currency: string`

      ISO 4217 code of the currency of `amount` and `increase_amount`.

    - `increase_amount: string`

      What the approval added to the limit that stopped the member, as a non-negative integer decimal string in the minor unit of `currency`.

- `resolved_at: string or null`

  format: date-time

- `resolved_by: BetaSpendLimitIncreaseRequestResolvedBy or null`

  Who approved or denied the increase request.

  - `BetaSpendLimitUserActor object`

    A user within the organization. `name` and `email_address` are
    null when the underlying account is unavailable or has been deleted;
    `deleted` is true only for deleted accounts.

  - `BetaSpendLimitScopedAPIKeyActor object`

    A scoped Admin API key acting on behalf of the organization.

- `spend_limit: BetaSpendLimit or null`

  A configured spend limit: a cap on metered spend for one scope and period.

  - `type: "spend_limit"`

    Object type. Always `spend_limit`.

    default: spend_limit

  - `id: string`

    Unique tagged ID of the spend limit (`spl_...`).

  - `amount: string or null`

    Limit amount as a non-negative integer decimal string in the minor unit of `currency` (cents for USD): "50000" is $500.00. `null` means no numeric cap is configured at this scope — see the effective report for whether a limit applies.

  - `auto_raise: BetaSpendLimitAutoRaise or null`

    Read-only. The automatic raise on this limit, or `null` if it has none. Only a Claude Enterprise member's per-user limit can have one. The raise is set when the member's spend-limit increase request is approved automatically, and Anthropic reverts the limit some time after the raise's `expires_at`. Setting the limit to a different amount before the revert, through this API or in claude.ai, ends the raise for good: this field becomes `null` and the limit is not reverted, even if a later write sets the raised amount again. Setting the same amount leaves the raise in place, and the limit still reverts. A later period's automatic approval can start a new raise on the same limit.

    - `expires_at: string`

      RFC 3339 datetime at which the raise expires: the start of the limit's next period. The limit keeps the raised amount until Anthropic reverts it some time later, so this can be in the past.

      format: date-time

    - `reverts_to: BetaSpendLimitAutoRaiseRevertsTo`

      What the revert does: restore the member's earlier per-user amount, or remove this limit so an inherited one applies again.

      - `BetaSpendLimitAutoRaiseRevertsToAmount object`

        The member had a per-user limit before the raise. The revert restores
        this amount.

        - `type: "amount"`

          Always `amount` for this variant.

          default: amount

        - `amount: string`

          The per-user limit the member had before the raise, as a non-negative integer decimal string in the minor unit of the limit's `currency`.

      - `BetaSpendLimitAutoRaiseRevertsToInherited object`

        The member had no per-user limit for this period before the raise. The
        revert removes this limit, and any inherited limit applies again.

        - `type: "inherited"`

          Always `inherited` for this variant.

          default: inherited

    - `spend_limit_increase_request_id: string`

      Tagged ID (`slir_...`) of the spend-limit increase request whose automatic approval set this limit.

  - `created_at: string`

    RFC 3339 datetime at which the spend limit was created.

    format: date-time

  - `currency: string`

    ISO 4217 code of the organization's billing currency; the unit for `amount`.

  - `is_enabled: boolean`

    Read-only. `false` when extra usage is switched off for this organization (`organization` limit); `amount` is kept and applies again when it's switched back on. Always `true` for other limits.

  - `period: BetaSpendLimitPeriod`

    Length of the window the limit resets over. `amount` caps spend within each period.

  - `scope: BetaSpendLimitUserScope or BetaSpendLimitSeatTierScope or BetaSpendLimitRBACGroupScope or 4 more`

    What the limit applies to. A tagged union on `type`; each variant carries the identifier for its scope.

    - `BetaSpendLimitUserScope object`

      Scope selecting a single member of the organization.

      - `type: "user"`

        Scope type. Always `user` for this scope.

        default: user

      - `user_id: string`

        Tagged ID of the member the spend limit applies to.

    - `BetaSpendLimitSeatTierScope object`

      - `type: "seat_tier"`

        default: seat_tier

      - `seat_tier: string`

    - `BetaSpendLimitRBACGroupScope object`

      - `type: "rbac_group"`

        default: rbac_group

      - `rbac_group_id: string`

    - `BetaSpendLimitOrganizationServiceScope object`

      - `type: "organization_service"`

        default: organization_service

      - `service: string`

    - `BetaSpendLimitOrganizationScope object`

      - `type: "organization"`

        default: organization

    - `BetaSpendLimitWorkspaceScope object`

      Scope selecting one workspace of a Claude Console organization.

      - `type: "workspace"`

        Scope type. Always `workspace` for this scope.

        default: workspace

      - `workspace_id: string`

        Tagged ID of the workspace the spend limit applies to.

    - `BetaSpendLimitUsageTierScope object`

      Scope of the monthly spend cap Anthropic sets for a Claude Console
      organization from its usage tier, or a higher cap Anthropic granted the
      organization. Read-only; its `created_at` and `updated_at` are the
      organization's creation time, so `amount` can change while `updated_at` stays
      the same.

      - `type: "usage_tier"`

        Scope type. Always `usage_tier` for this scope.

        default: usage_tier

  - `updated_at: string`

    RFC 3339 datetime at which the spend limit was last modified.

    format: date-time

- `spend_summary: BetaSpendSummary or null`

  Per-member effective-limit report row (`GET /spend_limits/effective`).

  - `actor: BetaSpendLimitUserActor or BetaSpendLimitScopedAPIKeyActor`

    - `BetaSpendLimitUserActor object`

      A user within the organization. `name` and `email_address` are
      null when the underlying account is unavailable or has been deleted;
      `deleted` is true only for deleted accounts.

    - `BetaSpendLimitScopedAPIKeyActor object`

      A scoped Admin API key acting on behalf of the organization.

  - `amount: string or null`

    Effective limit amount as a non-negative integer decimal string in the minor unit of `currency` (cents for USD). `null` means no limit applies for this row's `period` — each period resolves independently, so another period may still cap this member.

  - `auto_raise: BetaSpendLimitAutoRaise or null`

    The `auto_raise` of the limit that `spend_limit_id` identifies: `null` unless `source` is the member's own per-user limit (type `user`) and that limit has an automatic raise.

  - `currency: string`

    ISO 4217 code of the organization's billing currency; the unit for `amount` and `period_to_date_spend`.

  - `period: BetaSpendLimitPeriod`

    Period this row's effective limit and spend are reported for.

  - `period_to_date_spend: string`

    The member's spend so far in the current period, as a non-negative decimal string in the minor unit of `currency` (cents for USD). May carry fractional minor units up to three decimal places (e.g. `"12050.5"`) — metered usage is not rounded to whole cents. Reads as `"0"` when the spend reading is temporarily unavailable.

  - `scope: BetaSpendLimitUserScope or BetaSpendLimitSeatTierScope or BetaSpendLimitRBACGroupScope or 4 more`

    - `BetaSpendLimitUserScope object`

      Scope selecting a single member of the organization.

    - `BetaSpendLimitSeatTierScope object`

    - `BetaSpendLimitRBACGroupScope object`

    - `BetaSpendLimitOrganizationServiceScope object`

    - `BetaSpendLimitOrganizationScope object`

    - `BetaSpendLimitWorkspaceScope object`

      Scope selecting one workspace of a Claude Console organization.

    - `BetaSpendLimitUsageTierScope object`

      Scope of the monthly spend cap Anthropic sets for a Claude Console
      organization from its usage tier, or a higher cap Anthropic granted the
      organization. Read-only; its `created_at` and `updated_at` are the
      organization's creation time, so `amount` can change while `updated_at` stays
      the same.

  - `source: BetaSpendLimitUserScope or BetaSpendLimitSeatTierScope or BetaSpendLimitRBACGroupScope or 4 more`

    - `BetaSpendLimitUserScope object`

      Scope selecting a single member of the organization.

    - `BetaSpendLimitSeatTierScope object`

    - `BetaSpendLimitRBACGroupScope object`

    - `BetaSpendLimitOrganizationServiceScope object`

    - `BetaSpendLimitOrganizationScope object`

    - `BetaSpendLimitWorkspaceScope object`

      Scope selecting one workspace of a Claude Console organization.

    - `BetaSpendLimitUsageTierScope object`

      Scope of the monthly spend cap Anthropic sets for a Claude Console
      organization from its usage tier, or a higher cap Anthropic granted the
      organization. Read-only; its `created_at` and `updated_at` are the
      organization's creation time, so `amount` can change while `updated_at` stays
      the same.

  - `spend_limit_id: string`

- `status: BetaSpendLimitIncreaseRequestStatus`

  - `"approved"`

  - `"denied"`

  - `"pending"`

### Errors

Any method can also return the general [HTTP errors](https://platform.claude.com/docs/en/api/errors?sdk=http).

Each code below is the value of `error.details.error_code` in the response body.

- `sandbox_egress_restricted` (HTTP status 403)

  The request came from a Claude sandbox with restricted network access, which is not allowed to make this request. Send it from outside the sandbox, or from a sandbox with unrestricted network access.

### Example

```bash
curl https://api.anthropic.com/v1/organizations/spend_limit_increase_requests/$SPEND_LIMIT_INCREASE_REQUEST_ID/approve \
    -H 'Content-Type: application/json' \
    -H 'anthropic-version: 2026-10-21' \
    -H "Authorization: Bearer $ANTHROPIC_API_KEY" \
    -d '{
          "amount": "50000",
          "period": "monthly"
        }'
```

#### Response (200)

```json
{
  "id": "id",
  "actor": {
    "deleted": true,
    "email_address": "email_address",
    "name": "name",
    "type": "user_actor",
    "user_id": "user_01WxYzAbCdEfGhJkMnPqRsTu"
  },
  "created_at": "2019-12-27T18:11:19.117Z",
  "period": "daily",
  "resolution": {
    "type": "decision"
  },
  "resolved_at": "2019-12-27T18:11:19.117Z",
  "resolved_by": {
    "deleted": true,
    "email_address": "email_address",
    "name": "name",
    "type": "user_actor",
    "user_id": "user_01WxYzAbCdEfGhJkMnPqRsTu"
  },
  "spend_limit": {
    "id": "id",
    "amount": "50000",
    "auto_raise": {
      "expires_at": "2019-12-27T18:11:19.117Z",
      "reverts_to": {
        "amount": "50000",
        "type": "amount"
      },
      "spend_limit_increase_request_id": "spend_limit_increase_request_id"
    },
    "created_at": "2019-12-27T18:11:19.117Z",
    "currency": "USD",
    "is_enabled": true,
    "period": "daily",
    "scope": {
      "type": "user",
      "user_id": "user_01WxYzAbCdEfGhJkMnPqRsTu"
    },
    "type": "spend_limit",
    "updated_at": "2019-12-27T18:11:19.117Z"
  },
  "spend_summary": {
    "actor": {
      "deleted": true,
      "email_address": "email_address",
      "name": "name",
      "type": "user_actor",
      "user_id": "user_01WxYzAbCdEfGhJkMnPqRsTu"
    },
    "amount": "50000",
    "auto_raise": {
      "expires_at": "2019-12-27T18:11:19.117Z",
      "reverts_to": {
        "amount": "50000",
        "type": "amount"
      },
      "spend_limit_increase_request_id": "spend_limit_increase_request_id"
    },
    "currency": "USD",
    "period": "daily",
    "period_to_date_spend": "12050.5",
    "scope": {
      "type": "user",
      "user_id": "user_01WxYzAbCdEfGhJkMnPqRsTu"
    },
    "source": {
      "type": "user",
      "user_id": "user_01WxYzAbCdEfGhJkMnPqRsTu"
    },
    "spend_limit_id": "spend_limit_id"
  },
  "status": "approved",
  "type": "spend_limit_increase_request"
}
```

## Deny Spend Limit Increase Request

**POST** `/v1/organizations/spend_limit_increase_requests/{spend_limit_increase_request_id}/deny`

Deny a pending spend limit increase request.

Idempotent on `denied`; denying an already-`approved` request returns
400. Anthropic emails the requester unless `suppress_notification` is set.

### Path parameters

- `spend_limit_increase_request_id: string`

  ID of the spend limit increase request.

### Headers

- `"anthropic-version": optional string`

  The version of the Claude API you want to use.

  Read more about versioning and our version history [here](https://platform.claude.com/docs/en/api/versioning?sdk=http).

### Body parameters

- `suppress_notification: optional boolean`

### Returns

- `BetaSpendLimitIncreaseRequest object`

  - `type: "spend_limit_increase_request"`

    default: spend_limit_increase_request

  - `id: string`

  - `actor: BetaSpendLimitIncreaseRequestActor`

    Who submitted the increase request.

    - `BetaSpendLimitUserActor object`

      A user within the organization. `name` and `email_address` are
      null when the underlying account is unavailable or has been deleted;
      `deleted` is true only for deleted accounts.

      - `type: "user_actor"`

        Actor type. Always `user_actor`.

        default: user_actor

      - `deleted: boolean`

        True only when the underlying account has been deleted.

        default: false

      - `email_address: string or null`

        The user's email address. Null when the account is unavailable or has been deleted.

      - `name: string or null`

        The user's current display name. Null when the account is unavailable, has been deleted, or has no name set.

      - `user_id: string`

        Tagged ID of the user.

    - `BetaSpendLimitScopedAPIKeyActor object`

      A scoped Admin API key acting on behalf of the organization.

      - `type: "scoped_api_key_actor"`

        default: scoped_api_key_actor

      - `scoped_api_key_id: string`

  - `created_at: string`

    format: date-time

  - `period: BetaSpendLimitPeriod`

    - `"daily"`

    - `"monthly"`

    - `"weekly"`

  - `resolution: BetaSpendLimitIncreaseRequestResolution or null`

    How the request was resolved, or `null` while it is pending.

    - `BetaSpendLimitIncreaseRequestDecisionResolution object`

      The request was resolved in some way other than automatic approval: an
      approve or deny call to this API, an admin's action in claude.ai, or an
      action by Anthropic.

      - `type: "decision"`

        Always `decision` for this variant.

        default: decision

    - `BetaSpendLimitIncreaseRequestAutoApprovalResolution object`

      The request was approved automatically under the organization's
      auto-approval setting. The member's per-user limit for the request's
      `period` was raised by a fixed amount for the rest of that period. While
      the raise is in place, that limit's `auto_raise` field says when it
      expires.

      - `type: "auto_approval"`

        Always `auto_approval` for this variant.

        default: auto_approval

      - `amount: string`

        The per-user limit the approval set, as a non-negative integer decimal string in the minor unit of `currency`.

      - `currency: string`

        ISO 4217 code of the currency of `amount` and `increase_amount`.

      - `increase_amount: string`

        What the approval added to the limit that stopped the member, as a non-negative integer decimal string in the minor unit of `currency`.

  - `resolved_at: string or null`

    format: date-time

  - `resolved_by: BetaSpendLimitIncreaseRequestResolvedBy or null`

    Who approved or denied the increase request.

    - `BetaSpendLimitUserActor object`

      A user within the organization. `name` and `email_address` are
      null when the underlying account is unavailable or has been deleted;
      `deleted` is true only for deleted accounts.

    - `BetaSpendLimitScopedAPIKeyActor object`

      A scoped Admin API key acting on behalf of the organization.

  - `spend_summary: BetaSpendSummary or null`

    Per-member effective-limit report row (`GET /spend_limits/effective`).

    - `actor: BetaSpendLimitUserActor or BetaSpendLimitScopedAPIKeyActor`

      - `BetaSpendLimitUserActor object`

        A user within the organization. `name` and `email_address` are
        null when the underlying account is unavailable or has been deleted;
        `deleted` is true only for deleted accounts.

      - `BetaSpendLimitScopedAPIKeyActor object`

        A scoped Admin API key acting on behalf of the organization.

    - `amount: string or null`

      Effective limit amount as a non-negative integer decimal string in the minor unit of `currency` (cents for USD). `null` means no limit applies for this row's `period` — each period resolves independently, so another period may still cap this member.

    - `auto_raise: BetaSpendLimitAutoRaise or null`

      The `auto_raise` of the limit that `spend_limit_id` identifies: `null` unless `source` is the member's own per-user limit (type `user`) and that limit has an automatic raise.

      - `expires_at: string`

        RFC 3339 datetime at which the raise expires: the start of the limit's next period. The limit keeps the raised amount until Anthropic reverts it some time later, so this can be in the past.

        format: date-time

      - `reverts_to: BetaSpendLimitAutoRaiseRevertsTo`

        What the revert does: restore the member's earlier per-user amount, or remove this limit so an inherited one applies again.

        - `BetaSpendLimitAutoRaiseRevertsToAmount object`

          The member had a per-user limit before the raise. The revert restores
          this amount.

          - `type: "amount"`

            Always `amount` for this variant.

            default: amount

          - `amount: string`

            The per-user limit the member had before the raise, as a non-negative integer decimal string in the minor unit of the limit's `currency`.

        - `BetaSpendLimitAutoRaiseRevertsToInherited object`

          The member had no per-user limit for this period before the raise. The
          revert removes this limit, and any inherited limit applies again.

          - `type: "inherited"`

            Always `inherited` for this variant.

            default: inherited

      - `spend_limit_increase_request_id: string`

        Tagged ID (`slir_...`) of the spend-limit increase request whose automatic approval set this limit.

    - `currency: string`

      ISO 4217 code of the organization's billing currency; the unit for `amount` and `period_to_date_spend`.

    - `period: BetaSpendLimitPeriod`

      Period this row's effective limit and spend are reported for.

    - `period_to_date_spend: string`

      The member's spend so far in the current period, as a non-negative decimal string in the minor unit of `currency` (cents for USD). May carry fractional minor units up to three decimal places (e.g. `"12050.5"`) — metered usage is not rounded to whole cents. Reads as `"0"` when the spend reading is temporarily unavailable.

    - `scope: BetaSpendLimitUserScope or BetaSpendLimitSeatTierScope or BetaSpendLimitRBACGroupScope or 4 more`

      - `BetaSpendLimitUserScope object`

        Scope selecting a single member of the organization.

        - `type: "user"`

          Scope type. Always `user` for this scope.

          default: user

        - `user_id: string`

          Tagged ID of the member the spend limit applies to.

      - `BetaSpendLimitSeatTierScope object`

        - `type: "seat_tier"`

          default: seat_tier

        - `seat_tier: string`

      - `BetaSpendLimitRBACGroupScope object`

        - `type: "rbac_group"`

          default: rbac_group

        - `rbac_group_id: string`

      - `BetaSpendLimitOrganizationServiceScope object`

        - `type: "organization_service"`

          default: organization_service

        - `service: string`

      - `BetaSpendLimitOrganizationScope object`

        - `type: "organization"`

          default: organization

      - `BetaSpendLimitWorkspaceScope object`

        Scope selecting one workspace of a Claude Console organization.

        - `type: "workspace"`

          Scope type. Always `workspace` for this scope.

          default: workspace

        - `workspace_id: string`

          Tagged ID of the workspace the spend limit applies to.

      - `BetaSpendLimitUsageTierScope object`

        Scope of the monthly spend cap Anthropic sets for a Claude Console
        organization from its usage tier, or a higher cap Anthropic granted the
        organization. Read-only; its `created_at` and `updated_at` are the
        organization's creation time, so `amount` can change while `updated_at` stays
        the same.

        - `type: "usage_tier"`

          Scope type. Always `usage_tier` for this scope.

          default: usage_tier

    - `source: BetaSpendLimitUserScope or BetaSpendLimitSeatTierScope or BetaSpendLimitRBACGroupScope or 4 more`

      - `BetaSpendLimitUserScope object`

        Scope selecting a single member of the organization.

      - `BetaSpendLimitSeatTierScope object`

      - `BetaSpendLimitRBACGroupScope object`

      - `BetaSpendLimitOrganizationServiceScope object`

      - `BetaSpendLimitOrganizationScope object`

      - `BetaSpendLimitWorkspaceScope object`

        Scope selecting one workspace of a Claude Console organization.

      - `BetaSpendLimitUsageTierScope object`

        Scope of the monthly spend cap Anthropic sets for a Claude Console
        organization from its usage tier, or a higher cap Anthropic granted the
        organization. Read-only; its `created_at` and `updated_at` are the
        organization's creation time, so `amount` can change while `updated_at` stays
        the same.

    - `spend_limit_id: string`

  - `status: BetaSpendLimitIncreaseRequestStatus`

    - `"approved"`

    - `"denied"`

    - `"pending"`

### Errors

Any method can also return the general [HTTP errors](https://platform.claude.com/docs/en/api/errors?sdk=http).

Each code below is the value of `error.details.error_code` in the response body.

- `sandbox_egress_restricted` (HTTP status 403)

  The request came from a Claude sandbox with restricted network access, which is not allowed to make this request. Send it from outside the sandbox, or from a sandbox with unrestricted network access.

### Example

```bash
curl https://api.anthropic.com/v1/organizations/spend_limit_increase_requests/$SPEND_LIMIT_INCREASE_REQUEST_ID/deny \
    -H 'Content-Type: application/json' \
    -H 'anthropic-version: 2026-10-21' \
    -H "Authorization: Bearer $ANTHROPIC_API_KEY" \
    -d '{}'
```

#### Response (200)

```json
{
  "id": "id",
  "actor": {
    "deleted": true,
    "email_address": "email_address",
    "name": "name",
    "type": "user_actor",
    "user_id": "user_01WxYzAbCdEfGhJkMnPqRsTu"
  },
  "created_at": "2019-12-27T18:11:19.117Z",
  "period": "daily",
  "resolution": {
    "type": "decision"
  },
  "resolved_at": "2019-12-27T18:11:19.117Z",
  "resolved_by": {
    "deleted": true,
    "email_address": "email_address",
    "name": "name",
    "type": "user_actor",
    "user_id": "user_01WxYzAbCdEfGhJkMnPqRsTu"
  },
  "spend_summary": {
    "actor": {
      "deleted": true,
      "email_address": "email_address",
      "name": "name",
      "type": "user_actor",
      "user_id": "user_01WxYzAbCdEfGhJkMnPqRsTu"
    },
    "amount": "50000",
    "auto_raise": {
      "expires_at": "2019-12-27T18:11:19.117Z",
      "reverts_to": {
        "amount": "50000",
        "type": "amount"
      },
      "spend_limit_increase_request_id": "spend_limit_increase_request_id"
    },
    "currency": "USD",
    "period": "daily",
    "period_to_date_spend": "12050.5",
    "scope": {
      "type": "user",
      "user_id": "user_01WxYzAbCdEfGhJkMnPqRsTu"
    },
    "source": {
      "type": "user",
      "user_id": "user_01WxYzAbCdEfGhJkMnPqRsTu"
    },
    "spend_limit_id": "spend_limit_id"
  },
  "status": "approved",
  "type": "spend_limit_increase_request"
}
```

## Domain types

### Beta Spend Limit Increase Request

- `BetaSpendLimitIncreaseRequest object`

  - `type: "spend_limit_increase_request"`

    default: spend_limit_increase_request

  - `id: string`

  - `actor: BetaSpendLimitIncreaseRequestActor`

    Who submitted the increase request.

    - `BetaSpendLimitUserActor object`

      A user within the organization. `name` and `email_address` are
      null when the underlying account is unavailable or has been deleted;
      `deleted` is true only for deleted accounts.

      - `type: "user_actor"`

        Actor type. Always `user_actor`.

        default: user_actor

      - `deleted: boolean`

        True only when the underlying account has been deleted.

        default: false

      - `email_address: string or null`

        The user's email address. Null when the account is unavailable or has been deleted.

      - `name: string or null`

        The user's current display name. Null when the account is unavailable, has been deleted, or has no name set.

      - `user_id: string`

        Tagged ID of the user.

    - `BetaSpendLimitScopedAPIKeyActor object`

      A scoped Admin API key acting on behalf of the organization.

      - `type: "scoped_api_key_actor"`

        default: scoped_api_key_actor

      - `scoped_api_key_id: string`

  - `created_at: string`

    format: date-time

  - `period: BetaSpendLimitPeriod`

    - `"daily"`

    - `"monthly"`

    - `"weekly"`

  - `resolution: BetaSpendLimitIncreaseRequestResolution or null`

    How the request was resolved, or `null` while it is pending.

    - `BetaSpendLimitIncreaseRequestDecisionResolution object`

      The request was resolved in some way other than automatic approval: an
      approve or deny call to this API, an admin's action in claude.ai, or an
      action by Anthropic.

      - `type: "decision"`

        Always `decision` for this variant.

        default: decision

    - `BetaSpendLimitIncreaseRequestAutoApprovalResolution object`

      The request was approved automatically under the organization's
      auto-approval setting. The member's per-user limit for the request's
      `period` was raised by a fixed amount for the rest of that period. While
      the raise is in place, that limit's `auto_raise` field says when it
      expires.

      - `type: "auto_approval"`

        Always `auto_approval` for this variant.

        default: auto_approval

      - `amount: string`

        The per-user limit the approval set, as a non-negative integer decimal string in the minor unit of `currency`.

      - `currency: string`

        ISO 4217 code of the currency of `amount` and `increase_amount`.

      - `increase_amount: string`

        What the approval added to the limit that stopped the member, as a non-negative integer decimal string in the minor unit of `currency`.

  - `resolved_at: string or null`

    format: date-time

  - `resolved_by: BetaSpendLimitIncreaseRequestResolvedBy or null`

    Who approved or denied the increase request.

    - `BetaSpendLimitUserActor object`

      A user within the organization. `name` and `email_address` are
      null when the underlying account is unavailable or has been deleted;
      `deleted` is true only for deleted accounts.

    - `BetaSpendLimitScopedAPIKeyActor object`

      A scoped Admin API key acting on behalf of the organization.

  - `spend_summary: BetaSpendSummary or null`

    Per-member effective-limit report row (`GET /spend_limits/effective`).

    - `actor: BetaSpendLimitUserActor or BetaSpendLimitScopedAPIKeyActor`

      - `BetaSpendLimitUserActor object`

        A user within the organization. `name` and `email_address` are
        null when the underlying account is unavailable or has been deleted;
        `deleted` is true only for deleted accounts.

      - `BetaSpendLimitScopedAPIKeyActor object`

        A scoped Admin API key acting on behalf of the organization.

    - `amount: string or null`

      Effective limit amount as a non-negative integer decimal string in the minor unit of `currency` (cents for USD). `null` means no limit applies for this row's `period` — each period resolves independently, so another period may still cap this member.

    - `auto_raise: BetaSpendLimitAutoRaise or null`

      The `auto_raise` of the limit that `spend_limit_id` identifies: `null` unless `source` is the member's own per-user limit (type `user`) and that limit has an automatic raise.

      - `expires_at: string`

        RFC 3339 datetime at which the raise expires: the start of the limit's next period. The limit keeps the raised amount until Anthropic reverts it some time later, so this can be in the past.

        format: date-time

      - `reverts_to: BetaSpendLimitAutoRaiseRevertsTo`

        What the revert does: restore the member's earlier per-user amount, or remove this limit so an inherited one applies again.

        - `BetaSpendLimitAutoRaiseRevertsToAmount object`

          The member had a per-user limit before the raise. The revert restores
          this amount.

          - `type: "amount"`

            Always `amount` for this variant.

            default: amount

          - `amount: string`

            The per-user limit the member had before the raise, as a non-negative integer decimal string in the minor unit of the limit's `currency`.

        - `BetaSpendLimitAutoRaiseRevertsToInherited object`

          The member had no per-user limit for this period before the raise. The
          revert removes this limit, and any inherited limit applies again.

          - `type: "inherited"`

            Always `inherited` for this variant.

            default: inherited

      - `spend_limit_increase_request_id: string`

        Tagged ID (`slir_...`) of the spend-limit increase request whose automatic approval set this limit.

    - `currency: string`

      ISO 4217 code of the organization's billing currency; the unit for `amount` and `period_to_date_spend`.

    - `period: BetaSpendLimitPeriod`

      Period this row's effective limit and spend are reported for.

    - `period_to_date_spend: string`

      The member's spend so far in the current period, as a non-negative decimal string in the minor unit of `currency` (cents for USD). May carry fractional minor units up to three decimal places (e.g. `"12050.5"`) — metered usage is not rounded to whole cents. Reads as `"0"` when the spend reading is temporarily unavailable.

    - `scope: BetaSpendLimitUserScope or BetaSpendLimitSeatTierScope or BetaSpendLimitRBACGroupScope or 4 more`

      - `BetaSpendLimitUserScope object`

        Scope selecting a single member of the organization.

        - `type: "user"`

          Scope type. Always `user` for this scope.

          default: user

        - `user_id: string`

          Tagged ID of the member the spend limit applies to.

      - `BetaSpendLimitSeatTierScope object`

        - `type: "seat_tier"`

          default: seat_tier

        - `seat_tier: string`

      - `BetaSpendLimitRBACGroupScope object`

        - `type: "rbac_group"`

          default: rbac_group

        - `rbac_group_id: string`

      - `BetaSpendLimitOrganizationServiceScope object`

        - `type: "organization_service"`

          default: organization_service

        - `service: string`

      - `BetaSpendLimitOrganizationScope object`

        - `type: "organization"`

          default: organization

      - `BetaSpendLimitWorkspaceScope object`

        Scope selecting one workspace of a Claude Console organization.

        - `type: "workspace"`

          Scope type. Always `workspace` for this scope.

          default: workspace

        - `workspace_id: string`

          Tagged ID of the workspace the spend limit applies to.

      - `BetaSpendLimitUsageTierScope object`

        Scope of the monthly spend cap Anthropic sets for a Claude Console
        organization from its usage tier, or a higher cap Anthropic granted the
        organization. Read-only; its `created_at` and `updated_at` are the
        organization's creation time, so `amount` can change while `updated_at` stays
        the same.

        - `type: "usage_tier"`

          Scope type. Always `usage_tier` for this scope.

          default: usage_tier

    - `source: BetaSpendLimitUserScope or BetaSpendLimitSeatTierScope or BetaSpendLimitRBACGroupScope or 4 more`

      - `BetaSpendLimitUserScope object`

        Scope selecting a single member of the organization.

      - `BetaSpendLimitSeatTierScope object`

      - `BetaSpendLimitRBACGroupScope object`

      - `BetaSpendLimitOrganizationServiceScope object`

      - `BetaSpendLimitOrganizationScope object`

      - `BetaSpendLimitWorkspaceScope object`

        Scope selecting one workspace of a Claude Console organization.

      - `BetaSpendLimitUsageTierScope object`

        Scope of the monthly spend cap Anthropic sets for a Claude Console
        organization from its usage tier, or a higher cap Anthropic granted the
        organization. Read-only; its `created_at` and `updated_at` are the
        organization's creation time, so `amount` can change while `updated_at` stays
        the same.

    - `spend_limit_id: string`

  - `status: BetaSpendLimitIncreaseRequestStatus`

    - `"approved"`

    - `"denied"`

    - `"pending"`

### Beta Spend Limit Increase Request Actor

- `BetaSpendLimitIncreaseRequestActor = BetaSpendLimitUserActor or BetaSpendLimitScopedAPIKeyActor`

  Who submitted the increase request.

  - `BetaSpendLimitUserActor object`

    A user within the organization. `name` and `email_address` are
    null when the underlying account is unavailable or has been deleted;
    `deleted` is true only for deleted accounts.

    - `type: "user_actor"`

      Actor type. Always `user_actor`.

      default: user_actor

    - `deleted: boolean`

      True only when the underlying account has been deleted.

      default: false

    - `email_address: string or null`

      The user's email address. Null when the account is unavailable or has been deleted.

    - `name: string or null`

      The user's current display name. Null when the account is unavailable, has been deleted, or has no name set.

    - `user_id: string`

      Tagged ID of the user.

  - `BetaSpendLimitScopedAPIKeyActor object`

    A scoped Admin API key acting on behalf of the organization.

    - `type: "scoped_api_key_actor"`

      default: scoped_api_key_actor

    - `scoped_api_key_id: string`

### Beta Spend Limit Increase Request Auto Approval Resolution

- `BetaSpendLimitIncreaseRequestAutoApprovalResolution object`

  The request was approved automatically under the organization's
  auto-approval setting. The member's per-user limit for the request's
  `period` was raised by a fixed amount for the rest of that period. While
  the raise is in place, that limit's `auto_raise` field says when it
  expires.

  - `type: "auto_approval"`

    Always `auto_approval` for this variant.

    default: auto_approval

  - `amount: string`

    The per-user limit the approval set, as a non-negative integer decimal string in the minor unit of `currency`.

  - `currency: string`

    ISO 4217 code of the currency of `amount` and `increase_amount`.

  - `increase_amount: string`

    What the approval added to the limit that stopped the member, as a non-negative integer decimal string in the minor unit of `currency`.

### Beta Spend Limit Increase Request Decision Resolution

- `BetaSpendLimitIncreaseRequestDecisionResolution object`

  The request was resolved in some way other than automatic approval: an
  approve or deny call to this API, an admin's action in claude.ai, or an
  action by Anthropic.

  - `type: "decision"`

    Always `decision` for this variant.

    default: decision

### Beta Spend Limit Increase Request Resolution

- `BetaSpendLimitIncreaseRequestResolution = BetaSpendLimitIncreaseRequestDecisionResolution or BetaSpendLimitIncreaseRequestAutoApprovalResolution`

  How the request was resolved: `auto_approval` when it was approved automatically under the organization's auto-approval setting, and `decision` for every other resolution (an approve or deny call to this API, an admin's action in claude.ai, or an action by Anthropic).

  - `BetaSpendLimitIncreaseRequestDecisionResolution object`

    The request was resolved in some way other than automatic approval: an
    approve or deny call to this API, an admin's action in claude.ai, or an
    action by Anthropic.

    - `type: "decision"`

      Always `decision` for this variant.

      default: decision

  - `BetaSpendLimitIncreaseRequestAutoApprovalResolution object`

    The request was approved automatically under the organization's
    auto-approval setting. The member's per-user limit for the request's
    `period` was raised by a fixed amount for the rest of that period. While
    the raise is in place, that limit's `auto_raise` field says when it
    expires.

    - `type: "auto_approval"`

      Always `auto_approval` for this variant.

      default: auto_approval

    - `amount: string`

      The per-user limit the approval set, as a non-negative integer decimal string in the minor unit of `currency`.

    - `currency: string`

      ISO 4217 code of the currency of `amount` and `increase_amount`.

    - `increase_amount: string`

      What the approval added to the limit that stopped the member, as a non-negative integer decimal string in the minor unit of `currency`.

### Beta Spend Limit Increase Request Resolved By

- `BetaSpendLimitIncreaseRequestResolvedBy = BetaSpendLimitUserActor or BetaSpendLimitScopedAPIKeyActor`

  Who approved or denied the increase request.

  - `BetaSpendLimitUserActor object`

    A user within the organization. `name` and `email_address` are
    null when the underlying account is unavailable or has been deleted;
    `deleted` is true only for deleted accounts.

    - `type: "user_actor"`

      Actor type. Always `user_actor`.

      default: user_actor

    - `deleted: boolean`

      True only when the underlying account has been deleted.

      default: false

    - `email_address: string or null`

      The user's email address. Null when the account is unavailable or has been deleted.

    - `name: string or null`

      The user's current display name. Null when the account is unavailable, has been deleted, or has no name set.

    - `user_id: string`

      Tagged ID of the user.

  - `BetaSpendLimitScopedAPIKeyActor object`

    A scoped Admin API key acting on behalf of the organization.

    - `type: "scoped_api_key_actor"`

      default: scoped_api_key_actor

    - `scoped_api_key_id: string`

### Beta Spend Limit Increase Request Status

- `BetaSpendLimitIncreaseRequestStatus = "approved" or "denied" or "pending"`

  - `"approved"`

  - `"denied"`

  - `"pending"`

### Increase Request Approve Response

- `IncreaseRequestApproveResponse object`

  - `type: "spend_limit_increase_request"`

    default: spend_limit_increase_request

  - `id: string`

  - `actor: BetaSpendLimitIncreaseRequestActor`

    Who submitted the increase request.

    - `BetaSpendLimitUserActor object`

      A user within the organization. `name` and `email_address` are
      null when the underlying account is unavailable or has been deleted;
      `deleted` is true only for deleted accounts.

      - `type: "user_actor"`

        Actor type. Always `user_actor`.

        default: user_actor

      - `deleted: boolean`

        True only when the underlying account has been deleted.

        default: false

      - `email_address: string or null`

        The user's email address. Null when the account is unavailable or has been deleted.

      - `name: string or null`

        The user's current display name. Null when the account is unavailable, has been deleted, or has no name set.

      - `user_id: string`

        Tagged ID of the user.

    - `BetaSpendLimitScopedAPIKeyActor object`

      A scoped Admin API key acting on behalf of the organization.

      - `type: "scoped_api_key_actor"`

        default: scoped_api_key_actor

      - `scoped_api_key_id: string`

  - `created_at: string`

    format: date-time

  - `period: BetaSpendLimitPeriod`

    - `"daily"`

    - `"monthly"`

    - `"weekly"`

  - `resolution: BetaSpendLimitIncreaseRequestResolution or null`

    How the request was resolved, or `null` while it is pending.

    - `BetaSpendLimitIncreaseRequestDecisionResolution object`

      The request was resolved in some way other than automatic approval: an
      approve or deny call to this API, an admin's action in claude.ai, or an
      action by Anthropic.

      - `type: "decision"`

        Always `decision` for this variant.

        default: decision

    - `BetaSpendLimitIncreaseRequestAutoApprovalResolution object`

      The request was approved automatically under the organization's
      auto-approval setting. The member's per-user limit for the request's
      `period` was raised by a fixed amount for the rest of that period. While
      the raise is in place, that limit's `auto_raise` field says when it
      expires.

      - `type: "auto_approval"`

        Always `auto_approval` for this variant.

        default: auto_approval

      - `amount: string`

        The per-user limit the approval set, as a non-negative integer decimal string in the minor unit of `currency`.

      - `currency: string`

        ISO 4217 code of the currency of `amount` and `increase_amount`.

      - `increase_amount: string`

        What the approval added to the limit that stopped the member, as a non-negative integer decimal string in the minor unit of `currency`.

  - `resolved_at: string or null`

    format: date-time

  - `resolved_by: BetaSpendLimitIncreaseRequestResolvedBy or null`

    Who approved or denied the increase request.

    - `BetaSpendLimitUserActor object`

      A user within the organization. `name` and `email_address` are
      null when the underlying account is unavailable or has been deleted;
      `deleted` is true only for deleted accounts.

    - `BetaSpendLimitScopedAPIKeyActor object`

      A scoped Admin API key acting on behalf of the organization.

  - `spend_limit: BetaSpendLimit or null`

    A configured spend limit: a cap on metered spend for one scope and period.

    - `type: "spend_limit"`

      Object type. Always `spend_limit`.

      default: spend_limit

    - `id: string`

      Unique tagged ID of the spend limit (`spl_...`).

    - `amount: string or null`

      Limit amount as a non-negative integer decimal string in the minor unit of `currency` (cents for USD): "50000" is $500.00. `null` means no numeric cap is configured at this scope — see the effective report for whether a limit applies.

    - `auto_raise: BetaSpendLimitAutoRaise or null`

      Read-only. The automatic raise on this limit, or `null` if it has none. Only a Claude Enterprise member's per-user limit can have one. The raise is set when the member's spend-limit increase request is approved automatically, and Anthropic reverts the limit some time after the raise's `expires_at`. Setting the limit to a different amount before the revert, through this API or in claude.ai, ends the raise for good: this field becomes `null` and the limit is not reverted, even if a later write sets the raised amount again. Setting the same amount leaves the raise in place, and the limit still reverts. A later period's automatic approval can start a new raise on the same limit.

      - `expires_at: string`

        RFC 3339 datetime at which the raise expires: the start of the limit's next period. The limit keeps the raised amount until Anthropic reverts it some time later, so this can be in the past.

        format: date-time

      - `reverts_to: BetaSpendLimitAutoRaiseRevertsTo`

        What the revert does: restore the member's earlier per-user amount, or remove this limit so an inherited one applies again.

        - `BetaSpendLimitAutoRaiseRevertsToAmount object`

          The member had a per-user limit before the raise. The revert restores
          this amount.

          - `type: "amount"`

            Always `amount` for this variant.

            default: amount

          - `amount: string`

            The per-user limit the member had before the raise, as a non-negative integer decimal string in the minor unit of the limit's `currency`.

        - `BetaSpendLimitAutoRaiseRevertsToInherited object`

          The member had no per-user limit for this period before the raise. The
          revert removes this limit, and any inherited limit applies again.

          - `type: "inherited"`

            Always `inherited` for this variant.

            default: inherited

      - `spend_limit_increase_request_id: string`

        Tagged ID (`slir_...`) of the spend-limit increase request whose automatic approval set this limit.

    - `created_at: string`

      RFC 3339 datetime at which the spend limit was created.

      format: date-time

    - `currency: string`

      ISO 4217 code of the organization's billing currency; the unit for `amount`.

    - `is_enabled: boolean`

      Read-only. `false` when extra usage is switched off for this organization (`organization` limit); `amount` is kept and applies again when it's switched back on. Always `true` for other limits.

    - `period: BetaSpendLimitPeriod`

      Length of the window the limit resets over. `amount` caps spend within each period.

    - `scope: BetaSpendLimitUserScope or BetaSpendLimitSeatTierScope or BetaSpendLimitRBACGroupScope or 4 more`

      What the limit applies to. A tagged union on `type`; each variant carries the identifier for its scope.

      - `BetaSpendLimitUserScope object`

        Scope selecting a single member of the organization.

        - `type: "user"`

          Scope type. Always `user` for this scope.

          default: user

        - `user_id: string`

          Tagged ID of the member the spend limit applies to.

      - `BetaSpendLimitSeatTierScope object`

        - `type: "seat_tier"`

          default: seat_tier

        - `seat_tier: string`

      - `BetaSpendLimitRBACGroupScope object`

        - `type: "rbac_group"`

          default: rbac_group

        - `rbac_group_id: string`

      - `BetaSpendLimitOrganizationServiceScope object`

        - `type: "organization_service"`

          default: organization_service

        - `service: string`

      - `BetaSpendLimitOrganizationScope object`

        - `type: "organization"`

          default: organization

      - `BetaSpendLimitWorkspaceScope object`

        Scope selecting one workspace of a Claude Console organization.

        - `type: "workspace"`

          Scope type. Always `workspace` for this scope.

          default: workspace

        - `workspace_id: string`

          Tagged ID of the workspace the spend limit applies to.

      - `BetaSpendLimitUsageTierScope object`

        Scope of the monthly spend cap Anthropic sets for a Claude Console
        organization from its usage tier, or a higher cap Anthropic granted the
        organization. Read-only; its `created_at` and `updated_at` are the
        organization's creation time, so `amount` can change while `updated_at` stays
        the same.

        - `type: "usage_tier"`

          Scope type. Always `usage_tier` for this scope.

          default: usage_tier

    - `updated_at: string`

      RFC 3339 datetime at which the spend limit was last modified.

      format: date-time

  - `spend_summary: BetaSpendSummary or null`

    Per-member effective-limit report row (`GET /spend_limits/effective`).

    - `actor: BetaSpendLimitUserActor or BetaSpendLimitScopedAPIKeyActor`

      - `BetaSpendLimitUserActor object`

        A user within the organization. `name` and `email_address` are
        null when the underlying account is unavailable or has been deleted;
        `deleted` is true only for deleted accounts.

      - `BetaSpendLimitScopedAPIKeyActor object`

        A scoped Admin API key acting on behalf of the organization.

    - `amount: string or null`

      Effective limit amount as a non-negative integer decimal string in the minor unit of `currency` (cents for USD). `null` means no limit applies for this row's `period` — each period resolves independently, so another period may still cap this member.

    - `auto_raise: BetaSpendLimitAutoRaise or null`

      The `auto_raise` of the limit that `spend_limit_id` identifies: `null` unless `source` is the member's own per-user limit (type `user`) and that limit has an automatic raise.

    - `currency: string`

      ISO 4217 code of the organization's billing currency; the unit for `amount` and `period_to_date_spend`.

    - `period: BetaSpendLimitPeriod`

      Period this row's effective limit and spend are reported for.

    - `period_to_date_spend: string`

      The member's spend so far in the current period, as a non-negative decimal string in the minor unit of `currency` (cents for USD). May carry fractional minor units up to three decimal places (e.g. `"12050.5"`) — metered usage is not rounded to whole cents. Reads as `"0"` when the spend reading is temporarily unavailable.

    - `scope: BetaSpendLimitUserScope or BetaSpendLimitSeatTierScope or BetaSpendLimitRBACGroupScope or 4 more`

      - `BetaSpendLimitUserScope object`

        Scope selecting a single member of the organization.

      - `BetaSpendLimitSeatTierScope object`

      - `BetaSpendLimitRBACGroupScope object`

      - `BetaSpendLimitOrganizationServiceScope object`

      - `BetaSpendLimitOrganizationScope object`

      - `BetaSpendLimitWorkspaceScope object`

        Scope selecting one workspace of a Claude Console organization.

      - `BetaSpendLimitUsageTierScope object`

        Scope of the monthly spend cap Anthropic sets for a Claude Console
        organization from its usage tier, or a higher cap Anthropic granted the
        organization. Read-only; its `created_at` and `updated_at` are the
        organization's creation time, so `amount` can change while `updated_at` stays
        the same.

    - `source: BetaSpendLimitUserScope or BetaSpendLimitSeatTierScope or BetaSpendLimitRBACGroupScope or 4 more`

      - `BetaSpendLimitUserScope object`

        Scope selecting a single member of the organization.

      - `BetaSpendLimitSeatTierScope object`

      - `BetaSpendLimitRBACGroupScope object`

      - `BetaSpendLimitOrganizationServiceScope object`

      - `BetaSpendLimitOrganizationScope object`

      - `BetaSpendLimitWorkspaceScope object`

        Scope selecting one workspace of a Claude Console organization.

      - `BetaSpendLimitUsageTierScope object`

        Scope of the monthly spend cap Anthropic sets for a Claude Console
        organization from its usage tier, or a higher cap Anthropic granted the
        organization. Read-only; its `created_at` and `updated_at` are the
        organization's creation time, so `amount` can change while `updated_at` stays
        the same.

    - `spend_limit_id: string`

  - `status: BetaSpendLimitIncreaseRequestStatus`

    - `"approved"`

    - `"denied"`

    - `"pending"`