---
title: Installation Settings
url: https://platform.claude.com/docs/en/api/beta/organization/plugins/installation_settings
---

# Installation Settings

## List Plugin Installation Settings

**GET** `/v1/organizations/plugins/{plugin_id}/installation_settings`

List an organization-owned Plugin's installation settings, which say which
members it is for, most recently created first.

The list holds the Plugin's own organization-wide setting (absent while the Plugin
inherits its marketplace's default) and each RBAC Group's own setting. A
member-owned Plugin has shares instead, so this path returns 404 for one.

**Accepted credentials:** an Admin API key with the `read:plugins` or `read:org_audit` scope, or a Compliance Access Key with the `read:compliance_org_data` scope. That scope is accepted only while the Compliance API is enabled.

**Rate limit:** 300 requests per minute for the organization the key was created in (the parent organization, if the key has no organization of its own), shared by all Plugins API `GET` and validation requests.

The `anthropic-beta: ce-plugins-2026-09-01` header is accepted but not required. A request without it must send `anthropic-version`. The Plugins API is available to Claude Enterprise organizations only. It is not available to Claude Platform (Claude Console) organizations, or to organizations with HIPAA readiness enabled.

### Path parameters

- `plugin_id: string`

  ID of the Plugin (prefixed `plugin_`).

### Query parameters

- `limit: optional number`

  Number of items to return per page.

  Defaults to `20`. Ranges from `1` to `100`.

  default: 20, minimum: 1, maximum: 100

- `organization_id: optional string`

  For a `read:org_audit` or `read:compliance_org_data` key created for all of a parent organization's linked organizations: a child organization of that parent to read instead of the organization the key was created in, given as the organization's UUID or its `org_`-prefixed ID. A value that is neither returns a 400; an organization that is not a child of the key's parent, or where the Plugins API is not available, returns a 404. Any other key may pass only its own organization's ID here; another organization returns a 404. A key with no organization of its own must always pass `organization_id`.

- `page: optional string`

  Optionally set to the `next_page` token from the previous response.

  maxLength: 2048

- `target_type: optional "organization" or "rbac_group"`

  Only settings for this kind of target: `organization` (the organization-wide setting) or `rbac_group` (an RBAC Group's).

  - `"organization"`

  - `"rbac_group"`

### Headers

- `"anthropic-version": optional string`

  The version of the Claude API you want to use.

  Read more about versioning and our version history [here](https://platform.claude.com/docs/en/api/versioning?sdk=http).

- `"anthropic-beta": optional array of AnthropicBeta`

  Optional header to specify the beta version(s) you want to use.

  - `string`

  - `"computer-use-2024-10-22"`

  - `"computer-use-2025-01-24"`

  - `"output-128k-2025-02-19"`

  - `"mcp-client-2025-04-04"`

  - `"mcp-client-2025-11-20"`

  - `"dev-full-thinking-2025-05-14"`

  - `"interleaved-thinking-2025-05-14"`

  - `"code-execution-2025-05-22"`

  - `"context-1m-2025-08-07"`

  - `"context-management-2025-06-27"`

  - `"model-context-window-exceeded-2025-08-26"`

  - `"fast-mode-2026-02-01"`

  - `"output-300k-2026-03-24"`

  - `"user-profiles-2026-03-24"`

  - `"user-profiles-2026-08-18"`

  - `"user-profiles-2026-09-04"`

  - `"advisor-tool-2026-03-01"`

  - `"managed-agents-2026-04-01"`

  - `"dreaming-2026-04-21"`

  - `"thinking-token-count-2026-05-13"`

  - `"server-side-fallback-2026-06-01"`

  - `"server-side-fallback-2026-07-01"`

  - `"fallback-credit-2026-06-01"`

  - `"fallback-credit-2026-07-01"`

  - `"agent-memory-2026-07-22"`

  - `"mid-conversation-tool-changes-2026-07-01"`

  - `"compact-2026-01-12"`

  - `"computer-use-2025-11-24"`

  - `"mcp-tunnels-2026-06-22"`

  - `"structured-outputs-2025-11-13"`

  - `"task-budgets-2026-03-13"`

  - `"thinking-display-updates-2026-08-18"`

  - `"mid-conversation-output-config-2026-07-01"`

  - `"thinking-binding-controls-2026-08-01"`

  - `"mid-conversation-system-clear-at-2026-08-21"`

  - `"compact-2026-09-04"`

  - `"inline-tools-2026-09-15"`

  - `"mcp-client-2026-09-15"`

  - `"ce-plugins-2026-09-01"`

  - `"spend-limit-reads-2026-09-26"`

  - `"telemetry-destinations-2026-08-11"`

  - `"webhooks-2026-10-07"`

  - `"admin-user-sign-out-2026-10-08"`

  - `"message-threads-2026-08-12"`

  - `"analytics-usage-cost-2026-08-24"`

  - `"experimental-claude-tag-2026-10-21"`

  - `"admin-ip-allowlist-2026-10-22"`

  - `"ce-claude-code-managed-settings-2026-10-06"`

  - `"ce-connectors-2026-09-16"`

  - `"ce-project-tags-2026-10-09"`

  - `"efs-2026-10-01"`

  - `"google-managed-data-controls-2026-09-01"`

  - `"mcp-client-2026-11-21"`

  - `"platform-efs-attestation-2026-11-05"`

  - `"resumption-2026-10-08"`

  - `"thinking-display-titles-2026-12-01"`

  - `"user-profiles-billing-2026-10-01"`

### Returns

- `data: array of BetaPluginInstallationSetting`

  - `type: "plugin_installation_setting"`

    Always `plugin_installation_setting`.

    default: plugin_installation_setting

  - `created_at: string`

    When the target was first given a setting for this Plugin.

    format: date-time

  - `installation_preference: BetaPluginInstallationPreference`

    The setting the target holds for this Plugin. One of `required`, `auto_install`, `available`, `not_available`; a value this API does not yet name is returned as stored.

    - `"auto_install"`

    - `"available"`

    - `"not_available"`

    - `"required"`

  - `plugin_id: string`

    The Plugin's ID.

  - `target: BetaPluginInstallationTarget`

    Whose setting this is: `organization` (the Plugin's own organization-wide setting) or `rbac_group` (one RBAC Group's own setting).

    - `BetaPluginTargetOrganization object`

      - `type: "organization"`

        Every member of the organization.

        default: organization

    - `BetaPluginTargetRBACGroup object`

      - `type: "rbac_group"`

        An RBAC Group.

        default: rbac_group

      - `rbac_group_id: string`

        The RBAC Group's ID.

  - `updated_at: string`

    When its setting last changed.

    format: date-time

- `next_page: string or null`

  Token to provide in as `page` in the subsequent request to retrieve the next page of data.

### Example

```bash
curl https://api.anthropic.com/v1/organizations/plugins/$PLUGIN_ID/installation_settings \
    -H 'anthropic-version: 2026-10-21' \
    -H "Authorization: Bearer $ANTHROPIC_API_KEY"
```

#### Response (200)

```json
{
  "data": [
    {
      "created_at": "2026-03-14T09:26:53.589793Z",
      "installation_preference": "auto_install",
      "plugin_id": "plugin_01JyHfbRkZvD1gW7oTqXc3Ne",
      "target": {
        "type": "organization"
      },
      "type": "plugin_installation_setting",
      "updated_at": "2026-03-14T09:26:53.589793Z"
    }
  ],
  "next_page": "page_MjAyNi0wOS0xNlQxNDowNTowOVo"
}
```

## Set Plugin Installation Setting

**POST** `/v1/organizations/plugins/{plugin_id}/installation_settings/{target}`

Set or change an organization-owned Plugin's installation setting for the whole
organization or for one RBAC Group.

Writing the value a target already holds of its own changes nothing.

A member-owned Plugin has shares instead of installation settings, so this path
returns 404 for one.

Send a Plugin's installation-setting writes one at a time. If several writes for the
same Plugin arrive at the same time, the server handles them one after another and
can answer some of them with `503` instead of applying them. That `503` carries
`x-should-retry: true`, and the write is safe to repeat: wait a second or two, then
send it again.

**Accepted credentials:** an Admin API key with the `write:plugins` scope.

**Rate limit:** 60 requests per minute per organization, shared by all Plugins API requests that create, change, or delete something.

The `anthropic-beta: ce-plugins-2026-09-01` header is accepted but not required. A request without it must send `anthropic-version`. The Plugins API is available to Claude Enterprise organizations only. It is not available to Claude Platform (Claude Console) organizations, or to organizations with HIPAA readiness enabled.

### Path parameters

- `plugin_id: string`

  ID of the Plugin (prefixed `plugin_`).

- `target: string`

  The target whose setting is written: the literal `organization` for the Plugin's organization-wide setting, or an RBAC Group's ID (prefixed `rbac_group_`) for that group's own setting. Writing the `organization` target stops the Plugin from inheriting its marketplace's default, even when the value written equals that default.

### Headers

- `"anthropic-version": optional string`

  The version of the Claude API you want to use.

  Read more about versioning and our version history [here](https://platform.claude.com/docs/en/api/versioning?sdk=http).

- `"anthropic-beta": optional array of AnthropicBeta`

  Optional header to specify the beta version(s) you want to use.

  - `string`

  - `"computer-use-2024-10-22"`

  - `"computer-use-2025-01-24"`

  - `"output-128k-2025-02-19"`

  - `"mcp-client-2025-04-04"`

  - `"mcp-client-2025-11-20"`

  - `"dev-full-thinking-2025-05-14"`

  - `"interleaved-thinking-2025-05-14"`

  - `"code-execution-2025-05-22"`

  - `"context-1m-2025-08-07"`

  - `"context-management-2025-06-27"`

  - `"model-context-window-exceeded-2025-08-26"`

  - `"fast-mode-2026-02-01"`

  - `"output-300k-2026-03-24"`

  - `"user-profiles-2026-03-24"`

  - `"user-profiles-2026-08-18"`

  - `"user-profiles-2026-09-04"`

  - `"advisor-tool-2026-03-01"`

  - `"managed-agents-2026-04-01"`

  - `"dreaming-2026-04-21"`

  - `"thinking-token-count-2026-05-13"`

  - `"server-side-fallback-2026-06-01"`

  - `"server-side-fallback-2026-07-01"`

  - `"fallback-credit-2026-06-01"`

  - `"fallback-credit-2026-07-01"`

  - `"agent-memory-2026-07-22"`

  - `"mid-conversation-tool-changes-2026-07-01"`

  - `"compact-2026-01-12"`

  - `"computer-use-2025-11-24"`

  - `"mcp-tunnels-2026-06-22"`

  - `"structured-outputs-2025-11-13"`

  - `"task-budgets-2026-03-13"`

  - `"thinking-display-updates-2026-08-18"`

  - `"mid-conversation-output-config-2026-07-01"`

  - `"thinking-binding-controls-2026-08-01"`

  - `"mid-conversation-system-clear-at-2026-08-21"`

  - `"compact-2026-09-04"`

  - `"inline-tools-2026-09-15"`

  - `"mcp-client-2026-09-15"`

  - `"ce-plugins-2026-09-01"`

  - `"spend-limit-reads-2026-09-26"`

  - `"telemetry-destinations-2026-08-11"`

  - `"webhooks-2026-10-07"`

  - `"admin-user-sign-out-2026-10-08"`

  - `"message-threads-2026-08-12"`

  - `"analytics-usage-cost-2026-08-24"`

  - `"experimental-claude-tag-2026-10-21"`

  - `"admin-ip-allowlist-2026-10-22"`

  - `"ce-claude-code-managed-settings-2026-10-06"`

  - `"ce-connectors-2026-09-16"`

  - `"ce-project-tags-2026-10-09"`

  - `"efs-2026-10-01"`

  - `"google-managed-data-controls-2026-09-01"`

  - `"mcp-client-2026-11-21"`

  - `"platform-efs-attestation-2026-11-05"`

  - `"resumption-2026-10-08"`

  - `"thinking-display-titles-2026-12-01"`

  - `"user-profiles-billing-2026-10-01"`

### Body parameters

- `installation_preference: BetaPluginInstallationPreference`

  The installation setting the target is to hold for this Plugin: one of `required`, `auto_install`, `available`, `not_available`.

  - `"auto_install"`

  - `"available"`

  - `"not_available"`

  - `"required"`

### Returns

- `BetaPluginInstallationSetting object`

  The installation setting an organization-owned Plugin holds for one
  target. It has no ID of its own: it is addressed by the Plugin's ID and the
  target.

  - `type: "plugin_installation_setting"`

    Always `plugin_installation_setting`.

    default: plugin_installation_setting

  - `created_at: string`

    When the target was first given a setting for this Plugin.

    format: date-time

  - `installation_preference: BetaPluginInstallationPreference`

    The setting the target holds for this Plugin. One of `required`, `auto_install`, `available`, `not_available`; a value this API does not yet name is returned as stored.

    - `"auto_install"`

    - `"available"`

    - `"not_available"`

    - `"required"`

  - `plugin_id: string`

    The Plugin's ID.

  - `target: BetaPluginInstallationTarget`

    Whose setting this is: `organization` (the Plugin's own organization-wide setting) or `rbac_group` (one RBAC Group's own setting).

    - `BetaPluginTargetOrganization object`

      - `type: "organization"`

        Every member of the organization.

        default: organization

    - `BetaPluginTargetRBACGroup object`

      - `type: "rbac_group"`

        An RBAC Group.

        default: rbac_group

      - `rbac_group_id: string`

        The RBAC Group's ID.

  - `updated_at: string`

    When its setting last changed.

    format: date-time

### Errors

Any method can also return the general [HTTP errors](https://platform.claude.com/docs/en/api/errors?sdk=http).

Each code below is the value of `error.details.error_code` in the response body.

- `sandbox_egress_restricted` (HTTP status 403)

  The request came from a Claude sandbox with restricted network access, which is not allowed to make this request. Send it from outside the sandbox, or from a sandbox with unrestricted network access.

### Example

```bash
curl https://api.anthropic.com/v1/organizations/plugins/$PLUGIN_ID/installation_settings/$TARGET \
    -H 'Content-Type: application/json' \
    -H 'anthropic-version: 2026-10-21' \
    -H "Authorization: Bearer $ANTHROPIC_API_KEY" \
    -d '{
          "installation_preference": "required"
        }'
```

#### Response (200)

```json
{
  "created_at": "2026-03-14T09:26:53.589793Z",
  "installation_preference": "auto_install",
  "plugin_id": "plugin_01JyHfbRkZvD1gW7oTqXc3Ne",
  "target": {
    "type": "organization"
  },
  "type": "plugin_installation_setting",
  "updated_at": "2026-03-14T09:26:53.589793Z"
}
```

## Remove Plugin Installation Setting

**DELETE** `/v1/organizations/plugins/{plugin_id}/installation_settings/{target}`

Remove an organization-owned Plugin's own installation setting for the whole
organization or for one RBAC Group.

Removing the `organization` target returns the Plugin to its marketplace's default
installation setting and leaves the groups' settings in place. Removing a group's
setting makes the group's members fall back to the Plugin's organization-wide setting
or to the settings of their other groups.

A target that holds no setting of its own returns 404 (a Plugin that already inherits
its marketplace's default holds no `organization` setting), and so does a member-owned
Plugin.

A removal counts as one of the Plugin's installation-setting writes: send all of those
writes one at a time. If several arrive for the same Plugin at the same time, the server
handles them one after another and can answer some of them with `503` and
`x-should-retry: true` instead of applying them; wait a second or two and send the
removal again. A `404` on the repeat means the setting is already gone.

**Accepted credentials:** an Admin API key with the `write:plugins` scope.

**Rate limit:** 60 requests per minute per organization, shared by all Plugins API requests that create, change, or delete something.

The `anthropic-beta: ce-plugins-2026-09-01` header is accepted but not required. A request without it must send `anthropic-version`. The Plugins API is available to Claude Enterprise organizations only. It is not available to Claude Platform (Claude Console) organizations, or to organizations with HIPAA readiness enabled.

### Path parameters

- `plugin_id: string`

  ID of the Plugin (prefixed `plugin_`).

- `target: string`

  The target whose own setting is removed: the literal `organization` for the Plugin's organization-wide setting, or an RBAC Group's ID (prefixed `rbac_group_`) for that group's own setting. Removing the `organization` setting returns the Plugin to its marketplace's default.

### Headers

- `"anthropic-version": optional string`

  The version of the Claude API you want to use.

  Read more about versioning and our version history [here](https://platform.claude.com/docs/en/api/versioning?sdk=http).

- `"anthropic-beta": optional array of AnthropicBeta`

  Optional header to specify the beta version(s) you want to use.

  - `string`

  - `"computer-use-2024-10-22"`

  - `"computer-use-2025-01-24"`

  - `"output-128k-2025-02-19"`

  - `"mcp-client-2025-04-04"`

  - `"mcp-client-2025-11-20"`

  - `"dev-full-thinking-2025-05-14"`

  - `"interleaved-thinking-2025-05-14"`

  - `"code-execution-2025-05-22"`

  - `"context-1m-2025-08-07"`

  - `"context-management-2025-06-27"`

  - `"model-context-window-exceeded-2025-08-26"`

  - `"fast-mode-2026-02-01"`

  - `"output-300k-2026-03-24"`

  - `"user-profiles-2026-03-24"`

  - `"user-profiles-2026-08-18"`

  - `"user-profiles-2026-09-04"`

  - `"advisor-tool-2026-03-01"`

  - `"managed-agents-2026-04-01"`

  - `"dreaming-2026-04-21"`

  - `"thinking-token-count-2026-05-13"`

  - `"server-side-fallback-2026-06-01"`

  - `"server-side-fallback-2026-07-01"`

  - `"fallback-credit-2026-06-01"`

  - `"fallback-credit-2026-07-01"`

  - `"agent-memory-2026-07-22"`

  - `"mid-conversation-tool-changes-2026-07-01"`

  - `"compact-2026-01-12"`

  - `"computer-use-2025-11-24"`

  - `"mcp-tunnels-2026-06-22"`

  - `"structured-outputs-2025-11-13"`

  - `"task-budgets-2026-03-13"`

  - `"thinking-display-updates-2026-08-18"`

  - `"mid-conversation-output-config-2026-07-01"`

  - `"thinking-binding-controls-2026-08-01"`

  - `"mid-conversation-system-clear-at-2026-08-21"`

  - `"compact-2026-09-04"`

  - `"inline-tools-2026-09-15"`

  - `"mcp-client-2026-09-15"`

  - `"ce-plugins-2026-09-01"`

  - `"spend-limit-reads-2026-09-26"`

  - `"telemetry-destinations-2026-08-11"`

  - `"webhooks-2026-10-07"`

  - `"admin-user-sign-out-2026-10-08"`

  - `"message-threads-2026-08-12"`

  - `"analytics-usage-cost-2026-08-24"`

  - `"experimental-claude-tag-2026-10-21"`

  - `"admin-ip-allowlist-2026-10-22"`

  - `"ce-claude-code-managed-settings-2026-10-06"`

  - `"ce-connectors-2026-09-16"`

  - `"ce-project-tags-2026-10-09"`

  - `"efs-2026-10-01"`

  - `"google-managed-data-controls-2026-09-01"`

  - `"mcp-client-2026-11-21"`

  - `"platform-efs-attestation-2026-11-05"`

  - `"resumption-2026-10-08"`

  - `"thinking-display-titles-2026-12-01"`

  - `"user-profiles-billing-2026-10-01"`

### Returns

- `BetaDeletedPluginInstallationSetting object`

  Confirmation that one target's installation setting was removed, naming
  the Plugin and the target in place of an ID.

  - `type: "plugin_installation_setting_deleted"`

    Always `plugin_installation_setting_deleted`.

    default: plugin_installation_setting_deleted

  - `plugin_id: string`

    The Plugin's ID.

  - `target: BetaPluginInstallationTarget`

    Whose setting was removed.

    - `BetaPluginTargetOrganization object`

      - `type: "organization"`

        Every member of the organization.

        default: organization

    - `BetaPluginTargetRBACGroup object`

      - `type: "rbac_group"`

        An RBAC Group.

        default: rbac_group

      - `rbac_group_id: string`

        The RBAC Group's ID.

### Errors

Any method can also return the general [HTTP errors](https://platform.claude.com/docs/en/api/errors?sdk=http).

Each code below is the value of `error.details.error_code` in the response body.

- `sandbox_egress_restricted` (HTTP status 403)

  The request came from a Claude sandbox with restricted network access, which is not allowed to make this request. Send it from outside the sandbox, or from a sandbox with unrestricted network access.

### Example

```bash
curl https://api.anthropic.com/v1/organizations/plugins/$PLUGIN_ID/installation_settings/$TARGET \
    -X DELETE \
    -H 'anthropic-version: 2026-10-21' \
    -H "Authorization: Bearer $ANTHROPIC_API_KEY"
```

#### Response (200)

```json
{
  "plugin_id": "plugin_01JyHfbRkZvD1gW7oTqXc3Ne",
  "target": {
    "type": "organization"
  },
  "type": "plugin_installation_setting_deleted"
}
```

## Domain types

### Beta Deleted Plugin Installation Setting

- `BetaDeletedPluginInstallationSetting object`

  Confirmation that one target's installation setting was removed, naming
  the Plugin and the target in place of an ID.

  - `type: "plugin_installation_setting_deleted"`

    Always `plugin_installation_setting_deleted`.

    default: plugin_installation_setting_deleted

  - `plugin_id: string`

    The Plugin's ID.

  - `target: BetaPluginInstallationTarget`

    Whose setting was removed.

    - `BetaPluginTargetOrganization object`

      - `type: "organization"`

        Every member of the organization.

        default: organization

    - `BetaPluginTargetRBACGroup object`

      - `type: "rbac_group"`

        An RBAC Group.

        default: rbac_group

      - `rbac_group_id: string`

        The RBAC Group's ID.

### Beta Plugin Installation Setting

- `BetaPluginInstallationSetting object`

  The installation setting an organization-owned Plugin holds for one
  target. It has no ID of its own: it is addressed by the Plugin's ID and the
  target.

  - `type: "plugin_installation_setting"`

    Always `plugin_installation_setting`.

    default: plugin_installation_setting

  - `created_at: string`

    When the target was first given a setting for this Plugin.

    format: date-time

  - `installation_preference: BetaPluginInstallationPreference`

    The setting the target holds for this Plugin. One of `required`, `auto_install`, `available`, `not_available`; a value this API does not yet name is returned as stored.

    - `"auto_install"`

    - `"available"`

    - `"not_available"`

    - `"required"`

  - `plugin_id: string`

    The Plugin's ID.

  - `target: BetaPluginInstallationTarget`

    Whose setting this is: `organization` (the Plugin's own organization-wide setting) or `rbac_group` (one RBAC Group's own setting).

    - `BetaPluginTargetOrganization object`

      - `type: "organization"`

        Every member of the organization.

        default: organization

    - `BetaPluginTargetRBACGroup object`

      - `type: "rbac_group"`

        An RBAC Group.

        default: rbac_group

      - `rbac_group_id: string`

        The RBAC Group's ID.

  - `updated_at: string`

    When its setting last changed.

    format: date-time