---
title: Invites
url: https://platform.claude.com/docs/en/api/beta/organization/invites
---

# Invites

## Create Invite

**POST** `/v1/organizations/invites`

Invite a user to join the organization by email.

On plans that draw members from a finite pool of purchased seats, the invite automatically consumes a seat from the lowest tier with availability; there is no seat-tier parameter. When no seat is free the request fails with a 400 error rather than purchasing a seat.

### Headers

- `"anthropic-version": optional string`

  The version of the Claude API you want to use.

  Read more about versioning and our version history [here](https://platform.claude.com/docs/en/api/versioning?sdk=http).

### Body parameters

- `email: string`

  Email of the User.

  format: email

- `role: "billing" or "claude_code_user" or "developer" or 2 more`

  Role for the invited User.

  The accepted values depend on the organization type. Console and API organizations accept `user`, `developer`, `billing`, and `claude_code_user`; `admin` cannot be assigned through the API. Claude Enterprise organizations accept `user` and `managed`; inviting with the `managed` role requires the `write:rbac_groups` scope in addition to `write:members`.

  - `"billing"`

  - `"claude_code_user"`

  - `"developer"`

  - `"managed"`

  - `"user"`

- `rbac_group_ids: optional array of string`

  RBAC group IDs to assign to the User when the Invite is accepted. A non-empty array is accepted only for a Claude Enterprise organization with RBAC groups, and requires the key to carry the `write:rbac_groups` scope.

  maxItems: 100

### Returns

- `BetaOrganizationInvite object`

  - `type: "invite"`

    Object type.

    For Invites, this is always `"invite"`.

    default: invite

  - `id: string`

    ID of the Invite.

  - `accepted_at: string or null`

    RFC 3339 datetime string indicating when the Invite was accepted, or null.

    format: date-time

  - `created_by: BetaOrganizationInviteActor or null`

    Who sent the Invite: a User, a service account, an API key or Anthropic. Null if the sender isn't recorded.

    - `BetaOrganizationInviteUserActor object`

      - `type: "user_actor"`

        Actor type. Always `"user_actor"` for a User.

        default: user_actor

      - `user_id: string`

        ID of the User who sent the Invite.

    - `BetaOrganizationInviteServiceAccountActor object`

      - `type: "service_account_actor"`

        Actor type. Always `"service_account_actor"` for a service account.

        default: service_account_actor

      - `service_account_id: string`

        ID of the service account that sent the Invite.

    - `BetaOrganizationInviteAdminAPIKeyActor object`

      - `type: "admin_api_key_actor"`

        Actor type. Always `"admin_api_key_actor"` for an Admin API key.

        default: admin_api_key_actor

      - `admin_api_key_id: string`

        ID of the Admin API key that sent the Invite.

    - `BetaOrganizationInviteAPIActor object`

      - `type: "api_actor"`

        Actor type. Always `"api_actor"` for an API key.

        default: api_actor

      - `api_key_id: string`

        ID of the API key that sent the Invite.

    - `BetaOrganizationInviteAnthropicActor object`

      - `type: "anthropic_actor"`

        Actor type. Always `"anthropic_actor"` for Anthropic staff.

        default: anthropic_actor

      - `email_address: unknown or null`

        Always null. Anthropic staff aren't named.

  - `email: string`

    Email of the User being invited.

  - `expires_at: string`

    RFC 3339 datetime string indicating when the Invite expires.

    format: date-time

  - `invited_at: string`

    RFC 3339 datetime string indicating when the Invite was created.

    format: date-time

  - `rbac_group_ids: array of string`

    RBAC group IDs recorded on the Invite (Claude Enterprise organizations), to be assigned to the User when the Invite is accepted. `[]` when none.

  - `role: BetaOrganizationRole`

    Organization role of the User.

    - `"admin"`

    - `"billing"`

    - `"claude_code_user"`

    - `"developer"`

    - `"managed"`

    - `"membership_admin"`

    - `"owner"`

    - `"primary_owner"`

    - `"user"`

  - `status: "accepted" or "deleted" or "expired" or "pending"`

    Status of the Invite.

    - `"accepted"`

    - `"deleted"`

    - `"expired"`

    - `"pending"`

### Errors

Any method can also return the general [HTTP errors](https://platform.claude.com/docs/en/api/errors?sdk=http).

Each code below is the value of `error.details.error_code` in the response body.

- `already_member` (HTTP status 400)

  The email address already belongs to a user in the organization. The message names the user.

- `cannot_invite_emails_with_unverified_domains` (HTTP status 400)

  The email address's domain is not one of the verified domains of the organization's parent organization.

- `email_domain_not_allowed` (HTTP status 400)

  The organization restricts invites to an allowed list of email domains, and the list is empty or does not include the email address's domain.

- `invite_already_exists` (HTTP status 400)

  A pending invite already exists for the email address. The message names the invite.

- `org_member_limit_exceeded` (HTTP status 400)

  The organization has reached the member limit that Anthropic set for it. Pending invites count toward the limit.

- `rbac_group_grants_owner_access` (HTTP status 400)

  A role attached to an RBAC Group in the request grants owner access, so this API does not add members to that group (directly or through an invite), remove its members, or delete it. Make the change in the organization's admin settings in Claude.

- `rbac_group_owner_access_unconfirmed` (HTTP status 400)

  The API could not finish checking whether an RBAC Group in the request grants owner access, so it made no change. Retrying the same request will not help. Make the change in the organization's admin settings in Claude.

- `sandbox_egress_restricted` (HTTP status 403)

  The request came from a Claude sandbox with restricted network access, which is not allowed to make this request. Send it from outside the sandbox, or from a sandbox with unrestricted network access.

### Example

```bash
curl https://api.anthropic.com/v1/organizations/invites \
    -H 'Content-Type: application/json' \
    -H 'anthropic-version: 2026-10-21' \
    -H "Authorization: Bearer $ANTHROPIC_API_KEY" \
    -d '{
          "email": "user@example.com",
          "role": "user"
        }'
```

#### Response (200)

```json
{
  "id": "invite_015gWxCN9Hfg2QhZwTK7Mdeu",
  "accepted_at": "2019-12-27T18:11:19.117Z",
  "created_by": {
    "type": "user_actor",
    "user_id": "user_01WxYzAbCdEfGhJkMnPqRsTu"
  },
  "email": "user@example.com",
  "expires_at": "2024-11-20T23:58:27.427722Z",
  "invited_at": "2024-10-30T23:58:27.427722Z",
  "rbac_group_ids": [
    "string"
  ],
  "role": "admin",
  "status": "pending",
  "type": "invite"
}
```

## List Invites

**GET** `/v1/organizations/invites`

List the organization's invites.

### Query parameters

- `after_id: optional string`

  ID of the object to use as a cursor for pagination. When provided, returns the page of results immediately after this object.

- `before_id: optional string`

  ID of the object to use as a cursor for pagination. When provided, returns the page of results immediately before this object.

- `email: optional string`

  Filter by the email address the Invite was sent to. Matches the same way as the Users list's `email` filter (normalized, case-insensitive).

  format: email

- `limit: optional number`

  Number of items to return per page.

  Defaults to `20`. Ranges from `1` to `1000`.

  default: 20, minimum: 1, maximum: 1000

- `"roles[]": optional array of string`

  Filter to items whose `role` equals one of the supplied values. Repeatable; values are OR'ed together.

  Accepted values depend on the organization type: Console and API organizations accept `user`, `developer`, `billing`, `admin`, and `claude_code_user`; Claude Enterprise organizations accept `user`, `owner`, `primary_owner`, `membership_admin`, and `managed`.

- `"statuses[]": optional array of "accepted" or "expired" or "pending"`

  Filter by Invite status. Repeatable; values are OR'ed together. Omit to return `pending`, `accepted`, and `expired` Invites alike.

  - `"accepted"`

  - `"expired"`

  - `"pending"`

### Headers

- `"anthropic-version": optional string`

  The version of the Claude API you want to use.

  Read more about versioning and our version history [here](https://platform.claude.com/docs/en/api/versioning?sdk=http).

### Returns

- `data: array of BetaOrganizationInvite`

  - `type: "invite"`

    Object type.

    For Invites, this is always `"invite"`.

    default: invite

  - `id: string`

    ID of the Invite.

  - `accepted_at: string or null`

    RFC 3339 datetime string indicating when the Invite was accepted, or null.

    format: date-time

  - `created_by: BetaOrganizationInviteActor or null`

    Who sent the Invite: a User, a service account, an API key or Anthropic. Null if the sender isn't recorded.

    - `BetaOrganizationInviteUserActor object`

      - `type: "user_actor"`

        Actor type. Always `"user_actor"` for a User.

        default: user_actor

      - `user_id: string`

        ID of the User who sent the Invite.

    - `BetaOrganizationInviteServiceAccountActor object`

      - `type: "service_account_actor"`

        Actor type. Always `"service_account_actor"` for a service account.

        default: service_account_actor

      - `service_account_id: string`

        ID of the service account that sent the Invite.

    - `BetaOrganizationInviteAdminAPIKeyActor object`

      - `type: "admin_api_key_actor"`

        Actor type. Always `"admin_api_key_actor"` for an Admin API key.

        default: admin_api_key_actor

      - `admin_api_key_id: string`

        ID of the Admin API key that sent the Invite.

    - `BetaOrganizationInviteAPIActor object`

      - `type: "api_actor"`

        Actor type. Always `"api_actor"` for an API key.

        default: api_actor

      - `api_key_id: string`

        ID of the API key that sent the Invite.

    - `BetaOrganizationInviteAnthropicActor object`

      - `type: "anthropic_actor"`

        Actor type. Always `"anthropic_actor"` for Anthropic staff.

        default: anthropic_actor

      - `email_address: unknown or null`

        Always null. Anthropic staff aren't named.

  - `email: string`

    Email of the User being invited.

  - `expires_at: string`

    RFC 3339 datetime string indicating when the Invite expires.

    format: date-time

  - `invited_at: string`

    RFC 3339 datetime string indicating when the Invite was created.

    format: date-time

  - `rbac_group_ids: array of string`

    RBAC group IDs recorded on the Invite (Claude Enterprise organizations), to be assigned to the User when the Invite is accepted. `[]` when none.

  - `role: BetaOrganizationRole`

    Organization role of the User.

    - `"admin"`

    - `"billing"`

    - `"claude_code_user"`

    - `"developer"`

    - `"managed"`

    - `"membership_admin"`

    - `"owner"`

    - `"primary_owner"`

    - `"user"`

  - `status: "accepted" or "deleted" or "expired" or "pending"`

    Status of the Invite.

    - `"accepted"`

    - `"deleted"`

    - `"expired"`

    - `"pending"`

- `first_id: string or null`

  First ID in the `data` list. Can be used as the `before_id` for the previous page.

- `has_more: boolean`

  Indicates if there are more results in the requested page direction.

- `last_id: string or null`

  Last ID in the `data` list. Can be used as the `after_id` for the next page.

### Example

```bash
curl https://api.anthropic.com/v1/organizations/invites \
    -H 'anthropic-version: 2026-10-21' \
    -H "Authorization: Bearer $ANTHROPIC_API_KEY"
```

#### Response (200)

```json
{
  "data": [
    {
      "id": "invite_015gWxCN9Hfg2QhZwTK7Mdeu",
      "accepted_at": "2019-12-27T18:11:19.117Z",
      "created_by": {
        "type": "user_actor",
        "user_id": "user_01WxYzAbCdEfGhJkMnPqRsTu"
      },
      "email": "user@example.com",
      "expires_at": "2024-11-20T23:58:27.427722Z",
      "invited_at": "2024-10-30T23:58:27.427722Z",
      "rbac_group_ids": [
        "string"
      ],
      "role": "admin",
      "status": "pending",
      "type": "invite"
    }
  ],
  "first_id": "first_id",
  "has_more": true,
  "last_id": "last_id"
}
```

## Get Invite

**GET** `/v1/organizations/invites/{invite_id}`

Retrieve an invite by ID.

### Path parameters

- `invite_id: string`

  ID of the Invite.

### Headers

- `"anthropic-version": optional string`

  The version of the Claude API you want to use.

  Read more about versioning and our version history [here](https://platform.claude.com/docs/en/api/versioning?sdk=http).

### Returns

- `BetaOrganizationInvite object`

  - `type: "invite"`

    Object type.

    For Invites, this is always `"invite"`.

    default: invite

  - `id: string`

    ID of the Invite.

  - `accepted_at: string or null`

    RFC 3339 datetime string indicating when the Invite was accepted, or null.

    format: date-time

  - `created_by: BetaOrganizationInviteActor or null`

    Who sent the Invite: a User, a service account, an API key or Anthropic. Null if the sender isn't recorded.

    - `BetaOrganizationInviteUserActor object`

      - `type: "user_actor"`

        Actor type. Always `"user_actor"` for a User.

        default: user_actor

      - `user_id: string`

        ID of the User who sent the Invite.

    - `BetaOrganizationInviteServiceAccountActor object`

      - `type: "service_account_actor"`

        Actor type. Always `"service_account_actor"` for a service account.

        default: service_account_actor

      - `service_account_id: string`

        ID of the service account that sent the Invite.

    - `BetaOrganizationInviteAdminAPIKeyActor object`

      - `type: "admin_api_key_actor"`

        Actor type. Always `"admin_api_key_actor"` for an Admin API key.

        default: admin_api_key_actor

      - `admin_api_key_id: string`

        ID of the Admin API key that sent the Invite.

    - `BetaOrganizationInviteAPIActor object`

      - `type: "api_actor"`

        Actor type. Always `"api_actor"` for an API key.

        default: api_actor

      - `api_key_id: string`

        ID of the API key that sent the Invite.

    - `BetaOrganizationInviteAnthropicActor object`

      - `type: "anthropic_actor"`

        Actor type. Always `"anthropic_actor"` for Anthropic staff.

        default: anthropic_actor

      - `email_address: unknown or null`

        Always null. Anthropic staff aren't named.

  - `email: string`

    Email of the User being invited.

  - `expires_at: string`

    RFC 3339 datetime string indicating when the Invite expires.

    format: date-time

  - `invited_at: string`

    RFC 3339 datetime string indicating when the Invite was created.

    format: date-time

  - `rbac_group_ids: array of string`

    RBAC group IDs recorded on the Invite (Claude Enterprise organizations), to be assigned to the User when the Invite is accepted. `[]` when none.

  - `role: BetaOrganizationRole`

    Organization role of the User.

    - `"admin"`

    - `"billing"`

    - `"claude_code_user"`

    - `"developer"`

    - `"managed"`

    - `"membership_admin"`

    - `"owner"`

    - `"primary_owner"`

    - `"user"`

  - `status: "accepted" or "deleted" or "expired" or "pending"`

    Status of the Invite.

    - `"accepted"`

    - `"deleted"`

    - `"expired"`

    - `"pending"`

### Example

```bash
curl https://api.anthropic.com/v1/organizations/invites/$INVITE_ID \
    -H 'anthropic-version: 2026-10-21' \
    -H "Authorization: Bearer $ANTHROPIC_API_KEY"
```

#### Response (200)

```json
{
  "id": "invite_015gWxCN9Hfg2QhZwTK7Mdeu",
  "accepted_at": "2019-12-27T18:11:19.117Z",
  "created_by": {
    "type": "user_actor",
    "user_id": "user_01WxYzAbCdEfGhJkMnPqRsTu"
  },
  "email": "user@example.com",
  "expires_at": "2024-11-20T23:58:27.427722Z",
  "invited_at": "2024-10-30T23:58:27.427722Z",
  "rbac_group_ids": [
    "string"
  ],
  "role": "admin",
  "status": "pending",
  "type": "invite"
}
```

## Delete Invite

**DELETE** `/v1/organizations/invites/{invite_id}`

Delete a pending invite.

### Path parameters

- `invite_id: string`

  ID of the Invite.

### Headers

- `"anthropic-version": optional string`

  The version of the Claude API you want to use.

  Read more about versioning and our version history [here](https://platform.claude.com/docs/en/api/versioning?sdk=http).

### Returns

- `type: "invite_deleted"`

  Deleted object type.

  For Invites, this is always `"invite_deleted"`.

  default: invite_deleted

- `invite_id: string`

  ID of the Invite.

- `id: string`

  **Deprecated**: Use `invite_id` instead; `id` always has the same value.

  ID of the Invite.

### Errors

Any method can also return the general [HTTP errors](https://platform.claude.com/docs/en/api/errors?sdk=http).

Each code below is the value of `error.details.error_code` in the response body.

- `sandbox_egress_restricted` (HTTP status 403)

  The request came from a Claude sandbox with restricted network access, which is not allowed to make this request. Send it from outside the sandbox, or from a sandbox with unrestricted network access.

### Example

```bash
curl https://api.anthropic.com/v1/organizations/invites/$INVITE_ID \
    -X DELETE \
    -H 'anthropic-version: 2026-10-21' \
    -H "Authorization: Bearer $ANTHROPIC_API_KEY"
```

#### Response (200)

```json
{
  "id": "invite_015gWxCN9Hfg2QhZwTK7Mdeu",
  "invite_id": "invite_015gWxCN9Hfg2QhZwTK7Mdeu",
  "type": "invite_deleted"
}
```

## Domain types

### Beta Organization Invite

- `BetaOrganizationInvite object`

  - `type: "invite"`

    Object type.

    For Invites, this is always `"invite"`.

    default: invite

  - `id: string`

    ID of the Invite.

  - `accepted_at: string or null`

    RFC 3339 datetime string indicating when the Invite was accepted, or null.

    format: date-time

  - `created_by: BetaOrganizationInviteActor or null`

    Who sent the Invite: a User, a service account, an API key or Anthropic. Null if the sender isn't recorded.

    - `BetaOrganizationInviteUserActor object`

      - `type: "user_actor"`

        Actor type. Always `"user_actor"` for a User.

        default: user_actor

      - `user_id: string`

        ID of the User who sent the Invite.

    - `BetaOrganizationInviteServiceAccountActor object`

      - `type: "service_account_actor"`

        Actor type. Always `"service_account_actor"` for a service account.

        default: service_account_actor

      - `service_account_id: string`

        ID of the service account that sent the Invite.

    - `BetaOrganizationInviteAdminAPIKeyActor object`

      - `type: "admin_api_key_actor"`

        Actor type. Always `"admin_api_key_actor"` for an Admin API key.

        default: admin_api_key_actor

      - `admin_api_key_id: string`

        ID of the Admin API key that sent the Invite.

    - `BetaOrganizationInviteAPIActor object`

      - `type: "api_actor"`

        Actor type. Always `"api_actor"` for an API key.

        default: api_actor

      - `api_key_id: string`

        ID of the API key that sent the Invite.

    - `BetaOrganizationInviteAnthropicActor object`

      - `type: "anthropic_actor"`

        Actor type. Always `"anthropic_actor"` for Anthropic staff.

        default: anthropic_actor

      - `email_address: unknown or null`

        Always null. Anthropic staff aren't named.

  - `email: string`

    Email of the User being invited.

  - `expires_at: string`

    RFC 3339 datetime string indicating when the Invite expires.

    format: date-time

  - `invited_at: string`

    RFC 3339 datetime string indicating when the Invite was created.

    format: date-time

  - `rbac_group_ids: array of string`

    RBAC group IDs recorded on the Invite (Claude Enterprise organizations), to be assigned to the User when the Invite is accepted. `[]` when none.

  - `role: BetaOrganizationRole`

    Organization role of the User.

    - `"admin"`

    - `"billing"`

    - `"claude_code_user"`

    - `"developer"`

    - `"managed"`

    - `"membership_admin"`

    - `"owner"`

    - `"primary_owner"`

    - `"user"`

  - `status: "accepted" or "deleted" or "expired" or "pending"`

    Status of the Invite.

    - `"accepted"`

    - `"deleted"`

    - `"expired"`

    - `"pending"`

### Beta Organization Invite Actor

- `BetaOrganizationInviteActor = BetaOrganizationInviteUserActor or BetaOrganizationInviteServiceAccountActor or BetaOrganizationInviteAdminAPIKeyActor or 2 more`

  - `BetaOrganizationInviteUserActor object`

    - `type: "user_actor"`

      Actor type. Always `"user_actor"` for a User.

      default: user_actor

    - `user_id: string`

      ID of the User who sent the Invite.

  - `BetaOrganizationInviteServiceAccountActor object`

    - `type: "service_account_actor"`

      Actor type. Always `"service_account_actor"` for a service account.

      default: service_account_actor

    - `service_account_id: string`

      ID of the service account that sent the Invite.

  - `BetaOrganizationInviteAdminAPIKeyActor object`

    - `type: "admin_api_key_actor"`

      Actor type. Always `"admin_api_key_actor"` for an Admin API key.

      default: admin_api_key_actor

    - `admin_api_key_id: string`

      ID of the Admin API key that sent the Invite.

  - `BetaOrganizationInviteAPIActor object`

    - `type: "api_actor"`

      Actor type. Always `"api_actor"` for an API key.

      default: api_actor

    - `api_key_id: string`

      ID of the API key that sent the Invite.

  - `BetaOrganizationInviteAnthropicActor object`

    - `type: "anthropic_actor"`

      Actor type. Always `"anthropic_actor"` for Anthropic staff.

      default: anthropic_actor

    - `email_address: unknown or null`

      Always null. Anthropic staff aren't named.

### Beta Organization Invite Admin API Key Actor

- `BetaOrganizationInviteAdminAPIKeyActor object`

  - `type: "admin_api_key_actor"`

    Actor type. Always `"admin_api_key_actor"` for an Admin API key.

    default: admin_api_key_actor

  - `admin_api_key_id: string`

    ID of the Admin API key that sent the Invite.

### Beta Organization Invite Anthropic Actor

- `BetaOrganizationInviteAnthropicActor object`

  - `type: "anthropic_actor"`

    Actor type. Always `"anthropic_actor"` for Anthropic staff.

    default: anthropic_actor

  - `email_address: unknown or null`

    Always null. Anthropic staff aren't named.

### Beta Organization Invite API Actor

- `BetaOrganizationInviteAPIActor object`

  - `type: "api_actor"`

    Actor type. Always `"api_actor"` for an API key.

    default: api_actor

  - `api_key_id: string`

    ID of the API key that sent the Invite.

### Beta Organization Invite Service Account Actor

- `BetaOrganizationInviteServiceAccountActor object`

  - `type: "service_account_actor"`

    Actor type. Always `"service_account_actor"` for a service account.

    default: service_account_actor

  - `service_account_id: string`

    ID of the service account that sent the Invite.

### Beta Organization Invite User Actor

- `BetaOrganizationInviteUserActor object`

  - `type: "user_actor"`

    Actor type. Always `"user_actor"` for a User.

    default: user_actor

  - `user_id: string`

    ID of the User who sent the Invite.

### Invite Delete Response

- `InviteDeleteResponse object`

  - `type: "invite_deleted"`

    Deleted object type.

    For Invites, this is always `"invite_deleted"`.

    default: invite_deleted

  - `invite_id: string`

    ID of the Invite.

  - `id: string`

    **Deprecated**: Use `invite_id` instead; `id` always has the same value.

    ID of the Invite.