---
title: IP Allowlist
url: https://platform.claude.com/docs/en/api/beta/organization/ip_allowlist
---

# IP Allowlist

## Get IP Allowlist

**GET** `/v1/organizations/ip_allowlist`

Retrieve the organization's IP allowlist and whether it is enforced.

**Accepted credentials:** in a Claude Enterprise organization, an organization-level Admin API key with the `read:ip_allowlist`, `write:ip_allowlist` or `read:org_audit` scope. In a Claude Console organization, an Admin API key, an OAuth access token with the `org:admin` scope, or a personal key or service account key that isn't scoped to a workspace and whose linked account has the admin role.

While the list is enforced and holds a range, a request from an address outside it returns `403`.

Every request must include the beta header `anthropic-beta: admin-ip-allowlist-2026-10-22`. A request without it, or from an organization not enabled for this beta, returns `404`. The IP Allowlist API is in beta and is available to Claude Enterprise and Claude Console organizations. It is not available to organizations managed through a cloud provider.

### Headers

- `"anthropic-version": optional string`

  The version of the Claude API you want to use.

  Read more about versioning and our version history [here](https://platform.claude.com/docs/en/api/versioning?sdk=http).

- `"anthropic-beta": array of AnthropicBeta`

  This endpoint is in beta: requests must send `admin-ip-allowlist-2026-10-22` in this header.

  - `string`

  - `"computer-use-2024-10-22"`

  - `"computer-use-2025-01-24"`

  - `"output-128k-2025-02-19"`

  - `"mcp-client-2025-04-04"`

  - `"mcp-client-2025-11-20"`

  - `"dev-full-thinking-2025-05-14"`

  - `"interleaved-thinking-2025-05-14"`

  - `"code-execution-2025-05-22"`

  - `"context-1m-2025-08-07"`

  - `"context-management-2025-06-27"`

  - `"model-context-window-exceeded-2025-08-26"`

  - `"fast-mode-2026-02-01"`

  - `"output-300k-2026-03-24"`

  - `"user-profiles-2026-03-24"`

  - `"user-profiles-2026-08-18"`

  - `"user-profiles-2026-09-04"`

  - `"advisor-tool-2026-03-01"`

  - `"managed-agents-2026-04-01"`

  - `"dreaming-2026-04-21"`

  - `"thinking-token-count-2026-05-13"`

  - `"server-side-fallback-2026-06-01"`

  - `"server-side-fallback-2026-07-01"`

  - `"fallback-credit-2026-06-01"`

  - `"fallback-credit-2026-07-01"`

  - `"agent-memory-2026-07-22"`

  - `"mid-conversation-tool-changes-2026-07-01"`

  - `"compact-2026-01-12"`

  - `"computer-use-2025-11-24"`

  - `"mcp-tunnels-2026-06-22"`

  - `"structured-outputs-2025-11-13"`

  - `"task-budgets-2026-03-13"`

  - `"thinking-display-updates-2026-08-18"`

  - `"mid-conversation-output-config-2026-07-01"`

  - `"thinking-binding-controls-2026-08-01"`

  - `"mid-conversation-system-clear-at-2026-08-21"`

  - `"compact-2026-09-04"`

  - `"inline-tools-2026-09-15"`

  - `"mcp-client-2026-09-15"`

  - `"ce-plugins-2026-09-01"`

  - `"spend-limit-reads-2026-09-26"`

  - `"telemetry-destinations-2026-08-11"`

  - `"webhooks-2026-10-07"`

  - `"admin-user-sign-out-2026-10-08"`

  - `"message-threads-2026-08-12"`

  - `"analytics-usage-cost-2026-08-24"`

  - `"experimental-claude-tag-2026-10-21"`

  - `"admin-ip-allowlist-2026-10-22"`

  - `"ce-claude-code-managed-settings-2026-10-06"`

  - `"ce-connectors-2026-09-16"`

  - `"ce-project-tags-2026-10-09"`

  - `"efs-2026-10-01"`

  - `"google-managed-data-controls-2026-09-01"`

  - `"mcp-client-2026-11-21"`

  - `"platform-efs-attestation-2026-11-05"`

  - `"resumption-2026-10-08"`

  - `"thinking-display-titles-2026-12-01"`

  - `"user-profiles-billing-2026-10-01"`

### Returns

- `BetaIPAllowlist object`

  The organization's IP allowlist.

  - `type: "ip_allowlist"`

    default: ip_allowlist

  - `enforcement: BetaIPAllowlistEnforcement`

    Whether the list is enforced. Read-only: turn enforcement on or off in the organization's settings.

    - `BetaIPAllowlistEnforcementEnabled object`

      The organization's allowlist is enforced.

      - `type: "enabled"`

        default: enabled

      - `admin_access: BetaIPAllowlistAdminAccess`

        Whether people who manage the list may open its settings page from an address outside it, where that page is available. This does not exempt API keys.

        - `BetaIPAllowlistAdminAccessAnyAddress object`

          People who manage the list may open its settings page from any address.

          - `type: "any_address"`

            default: any_address

        - `BetaIPAllowlistAdminAccessListedAddressesOnly object`

          People who manage the list must open its settings page from a listed address.

          - `type: "listed_addresses_only"`

            default: listed_addresses_only

    - `BetaIPAllowlistEnforcementDisabled object`

      The organization's allowlist is not enforced.

      - `type: "disabled"`

        default: disabled

  - `ip_ranges: array of string`

    The allowed ranges in CIDR notation, sorted by their text.

  - `ip_ranges_version: string`

    An opaque version of `ip_ranges`. Send it with a replace, so that the replace cannot overwrite a change made since this read.

### Errors

Any method can also return the general [HTTP errors](https://platform.claude.com/docs/en/api/errors?sdk=http).

Each code below is the value of `error.details.error_code` in the response body.

- `organization_type_not_supported` (HTTP status 400)

  The endpoint does not support the organization's type. Each endpoint's description says which organization types it supports.

- `ip_not_in_allowed_range` (HTTP status 403)

  The organization's IP allowlist is enforced, and the request came from an address outside it or from an unknown address.

- `sandbox_egress_restricted` (HTTP status 403)

  The request came from a Claude sandbox with restricted network access, which is not allowed to make this request. Send it from outside the sandbox, or from a sandbox with unrestricted network access.

### Example

```bash
curl https://api.anthropic.com/v1/organizations/ip_allowlist \
    -H 'anthropic-version: 2026-10-21' \
    -H 'anthropic-beta: admin-ip-allowlist-2026-10-22' \
    -H "Authorization: Bearer $ANTHROPIC_API_KEY"
```

#### Response (200)

```json
{
  "enforcement": {
    "admin_access": {
      "type": "any_address"
    },
    "type": "enabled"
  },
  "ip_ranges": [
    "192.0.2.0/24",
    "2001:db8::/48"
  ],
  "ip_ranges_version": "308c1d686d21b8f5ba8ad995ce27a5c68ffb2278b0979e6446406b4fdb02a5ae",
  "type": "ip_allowlist"
}
```

## Replace IP Allowlist

**POST** `/v1/organizations/ip_allowlist`

Replace the organization's IP allowlist with a new list, in one atomic write. Ranges the request leaves out are removed. This does not turn enforcement on or off.

Send the `ip_ranges_version` from the read the change is based on. If the list has changed since then and the request would change it, the request returns `409` with the error code `ip_allowlist_version_mismatch`: read the list again, reapply your change to it, and send the new version.

While the list is enforced, it cannot be empty and must include the address the request comes from. Only that address is checked, so a replace can shut out your other systems. A change normally applies within about 15 minutes and can take longer. Until then, a removed range can still be accepted and an added one refused, so wait before you move traffic to a new range.

A request cannot grow the list past 1,000 ranges, and a new range can be no broader than `/8` in IPv4 or `/32` in IPv6. One request can add and remove up to 450 ranges in total, so make a larger change over several requests.

An SDK can retry a request by itself, so an error can follow an attempt that applied. Wait a few seconds and read the list before you retry.

**Accepted credentials:** in a Claude Enterprise organization, an organization-level Admin API key with the `write:ip_allowlist` scope. In a Claude Console organization, an Admin API key, an OAuth access token with the `org:admin` scope, or a personal key or service account key that isn't scoped to a workspace and whose linked account has the admin role.

While the list is enforced and holds a range, a request from an address outside it returns `403`.

Every request must include the beta header `anthropic-beta: admin-ip-allowlist-2026-10-22`. A request without it, or from an organization not enabled for this beta, returns `404`. The IP Allowlist API is in beta and is available to Claude Enterprise and Claude Console organizations. It is not available to organizations managed through a cloud provider.

### Headers

- `"anthropic-version": optional string`

  The version of the Claude API you want to use.

  Read more about versioning and our version history [here](https://platform.claude.com/docs/en/api/versioning?sdk=http).

- `"anthropic-beta": array of AnthropicBeta`

  This endpoint is in beta: requests must send `admin-ip-allowlist-2026-10-22` in this header.

  - `string`

  - `"computer-use-2024-10-22"`

  - `"computer-use-2025-01-24"`

  - `"output-128k-2025-02-19"`

  - `"mcp-client-2025-04-04"`

  - `"mcp-client-2025-11-20"`

  - `"dev-full-thinking-2025-05-14"`

  - `"interleaved-thinking-2025-05-14"`

  - `"code-execution-2025-05-22"`

  - `"context-1m-2025-08-07"`

  - `"context-management-2025-06-27"`

  - `"model-context-window-exceeded-2025-08-26"`

  - `"fast-mode-2026-02-01"`

  - `"output-300k-2026-03-24"`

  - `"user-profiles-2026-03-24"`

  - `"user-profiles-2026-08-18"`

  - `"user-profiles-2026-09-04"`

  - `"advisor-tool-2026-03-01"`

  - `"managed-agents-2026-04-01"`

  - `"dreaming-2026-04-21"`

  - `"thinking-token-count-2026-05-13"`

  - `"server-side-fallback-2026-06-01"`

  - `"server-side-fallback-2026-07-01"`

  - `"fallback-credit-2026-06-01"`

  - `"fallback-credit-2026-07-01"`

  - `"agent-memory-2026-07-22"`

  - `"mid-conversation-tool-changes-2026-07-01"`

  - `"compact-2026-01-12"`

  - `"computer-use-2025-11-24"`

  - `"mcp-tunnels-2026-06-22"`

  - `"structured-outputs-2025-11-13"`

  - `"task-budgets-2026-03-13"`

  - `"thinking-display-updates-2026-08-18"`

  - `"mid-conversation-output-config-2026-07-01"`

  - `"thinking-binding-controls-2026-08-01"`

  - `"mid-conversation-system-clear-at-2026-08-21"`

  - `"compact-2026-09-04"`

  - `"inline-tools-2026-09-15"`

  - `"mcp-client-2026-09-15"`

  - `"ce-plugins-2026-09-01"`

  - `"spend-limit-reads-2026-09-26"`

  - `"telemetry-destinations-2026-08-11"`

  - `"webhooks-2026-10-07"`

  - `"admin-user-sign-out-2026-10-08"`

  - `"message-threads-2026-08-12"`

  - `"analytics-usage-cost-2026-08-24"`

  - `"experimental-claude-tag-2026-10-21"`

  - `"admin-ip-allowlist-2026-10-22"`

  - `"ce-claude-code-managed-settings-2026-10-06"`

  - `"ce-connectors-2026-09-16"`

  - `"ce-project-tags-2026-10-09"`

  - `"efs-2026-10-01"`

  - `"google-managed-data-controls-2026-09-01"`

  - `"mcp-client-2026-11-21"`

  - `"platform-efs-attestation-2026-11-05"`

  - `"resumption-2026-10-08"`

  - `"thinking-display-titles-2026-12-01"`

  - `"user-profiles-billing-2026-10-01"`

### Body parameters

- `ip_ranges: array of string`

  Every range the list should hold, each an IPv4 or IPv6 range in CIDR notation or a single address. The response returns each range in a normalized form, so `10.0.0.5/24` becomes `10.0.0.0/24`.

  maxItems: 5000

- `ip_ranges_version: string`

  The `ip_ranges_version` from the read or replace this change is based on.

### Returns

- `BetaIPAllowlist object`

  The organization's IP allowlist.

  - `type: "ip_allowlist"`

    default: ip_allowlist

  - `enforcement: BetaIPAllowlistEnforcement`

    Whether the list is enforced. Read-only: turn enforcement on or off in the organization's settings.

    - `BetaIPAllowlistEnforcementEnabled object`

      The organization's allowlist is enforced.

      - `type: "enabled"`

        default: enabled

      - `admin_access: BetaIPAllowlistAdminAccess`

        Whether people who manage the list may open its settings page from an address outside it, where that page is available. This does not exempt API keys.

        - `BetaIPAllowlistAdminAccessAnyAddress object`

          People who manage the list may open its settings page from any address.

          - `type: "any_address"`

            default: any_address

        - `BetaIPAllowlistAdminAccessListedAddressesOnly object`

          People who manage the list must open its settings page from a listed address.

          - `type: "listed_addresses_only"`

            default: listed_addresses_only

    - `BetaIPAllowlistEnforcementDisabled object`

      The organization's allowlist is not enforced.

      - `type: "disabled"`

        default: disabled

  - `ip_ranges: array of string`

    The allowed ranges in CIDR notation, sorted by their text.

  - `ip_ranges_version: string`

    An opaque version of `ip_ranges`. Send it with a replace, so that the replace cannot overwrite a change made since this read.

### Errors

Any method can also return the general [HTTP errors](https://platform.claude.com/docs/en/api/errors?sdk=http).

Each code below is the value of `error.details.error_code` in the response body.

- `ip_allowlist_cannot_remove_last_range` (HTTP status 400)

  The list cannot be empty while it is enforced. Add a range, or turn enforcement off first.

- `ip_allowlist_duplicate_range` (HTTP status 400)

  Two elements of `ip_ranges` are the same network.

- `ip_allowlist_range_too_broad` (HTTP status 400)

  A range the request adds is broader than the API accepts.

- `ip_allowlist_too_many_changes` (HTTP status 400)

  The request adds and removes more ranges than one request can. Make the change over several requests.

- `ip_allowlist_too_many_ranges` (HTTP status 400)

  The list would grow past the most ranges it can hold.

- `ip_allowlist_would_lock_out` (HTTP status 400)

  The list is enforced, and the new list leaves out the address the request came from.

- `organization_type_not_supported` (HTTP status 400)

  The endpoint does not support the organization's type. Each endpoint's description says which organization types it supports.

- `ip_allowlist_changes_disabled` (HTTP status 403)

  Anthropic sets this organization's IP allowlist, so only Anthropic support can change it.

- `ip_not_in_allowed_range` (HTTP status 403)

  The organization's IP allowlist is enforced, and the request came from an address outside it or from an unknown address.

- `sandbox_egress_restricted` (HTTP status 403)

  The request came from a Claude sandbox with restricted network access, which is not allowed to make this request. Send it from outside the sandbox, or from a sandbox with unrestricted network access.

- `ip_allowlist_busy` (HTTP status 409)

  Other changes to the organization were in progress, so nothing was saved. Repeat the request.

- `ip_allowlist_version_mismatch` (HTTP status 409)

  The list has changed since `ip_ranges_version` was read, so nothing was saved. Read the list again.

### Example

```bash
curl https://api.anthropic.com/v1/organizations/ip_allowlist \
    -H 'Content-Type: application/json' \
    -H 'anthropic-version: 2026-10-21' \
    -H 'anthropic-beta: admin-ip-allowlist-2026-10-22' \
    -H "Authorization: Bearer $ANTHROPIC_API_KEY" \
    -d '{
          "ip_ranges": [
            "192.0.2.0/24",
            "2001:db8::/48"
          ],
          "ip_ranges_version": "308c1d686d21b8f5ba8ad995ce27a5c68ffb2278b0979e6446406b4fdb02a5ae"
        }'
```

#### Response (200)

```json
{
  "enforcement": {
    "admin_access": {
      "type": "any_address"
    },
    "type": "enabled"
  },
  "ip_ranges": [
    "192.0.2.0/24",
    "2001:db8::/48"
  ],
  "ip_ranges_version": "308c1d686d21b8f5ba8ad995ce27a5c68ffb2278b0979e6446406b4fdb02a5ae",
  "type": "ip_allowlist"
}
```

## Domain types

### Beta IP Allowlist

- `BetaIPAllowlist object`

  The organization's IP allowlist.

  - `type: "ip_allowlist"`

    default: ip_allowlist

  - `enforcement: BetaIPAllowlistEnforcement`

    Whether the list is enforced. Read-only: turn enforcement on or off in the organization's settings.

    - `BetaIPAllowlistEnforcementEnabled object`

      The organization's allowlist is enforced.

      - `type: "enabled"`

        default: enabled

      - `admin_access: BetaIPAllowlistAdminAccess`

        Whether people who manage the list may open its settings page from an address outside it, where that page is available. This does not exempt API keys.

        - `BetaIPAllowlistAdminAccessAnyAddress object`

          People who manage the list may open its settings page from any address.

          - `type: "any_address"`

            default: any_address

        - `BetaIPAllowlistAdminAccessListedAddressesOnly object`

          People who manage the list must open its settings page from a listed address.

          - `type: "listed_addresses_only"`

            default: listed_addresses_only

    - `BetaIPAllowlistEnforcementDisabled object`

      The organization's allowlist is not enforced.

      - `type: "disabled"`

        default: disabled

  - `ip_ranges: array of string`

    The allowed ranges in CIDR notation, sorted by their text.

  - `ip_ranges_version: string`

    An opaque version of `ip_ranges`. Send it with a replace, so that the replace cannot overwrite a change made since this read.

### Beta IP Allowlist Admin Access

- `BetaIPAllowlistAdminAccess = BetaIPAllowlistAdminAccessAnyAddress or BetaIPAllowlistAdminAccessListedAddressesOnly`

  - `BetaIPAllowlistAdminAccessAnyAddress object`

    People who manage the list may open its settings page from any address.

    - `type: "any_address"`

      default: any_address

  - `BetaIPAllowlistAdminAccessListedAddressesOnly object`

    People who manage the list must open its settings page from a listed address.

    - `type: "listed_addresses_only"`

      default: listed_addresses_only

### Beta IP Allowlist Admin Access Any Address

- `BetaIPAllowlistAdminAccessAnyAddress object`

  People who manage the list may open its settings page from any address.

  - `type: "any_address"`

    default: any_address

### Beta IP Allowlist Admin Access Listed Addresses Only

- `BetaIPAllowlistAdminAccessListedAddressesOnly object`

  People who manage the list must open its settings page from a listed address.

  - `type: "listed_addresses_only"`

    default: listed_addresses_only

### Beta IP Allowlist Busy Error Details

- `BetaIPAllowlistBusyErrorDetails object`

  - `error_code: "ip_allowlist_busy"`

### Beta IP Allowlist Cannot Remove Last Range Error Details

- `BetaIPAllowlistCannotRemoveLastRangeErrorDetails object`

  - `error_code: "ip_allowlist_cannot_remove_last_range"`

### Beta IP Allowlist Changes Disabled Error Details

- `BetaIPAllowlistChangesDisabledErrorDetails object`

  - `error_code: "ip_allowlist_changes_disabled"`

### Beta IP Allowlist Duplicate Range Error Details

- `BetaIPAllowlistDuplicateRangeErrorDetails object`

  - `error_code: "ip_allowlist_duplicate_range"`

  - `ip_range: string`

    The network, normalized.

### Beta IP Allowlist Enforcement

- `BetaIPAllowlistEnforcement = BetaIPAllowlistEnforcementEnabled or BetaIPAllowlistEnforcementDisabled`

  - `BetaIPAllowlistEnforcementEnabled object`

    The organization's allowlist is enforced.

    - `type: "enabled"`

      default: enabled

    - `admin_access: BetaIPAllowlistAdminAccess`

      Whether people who manage the list may open its settings page from an address outside it, where that page is available. This does not exempt API keys.

      - `BetaIPAllowlistAdminAccessAnyAddress object`

        People who manage the list may open its settings page from any address.

        - `type: "any_address"`

          default: any_address

      - `BetaIPAllowlistAdminAccessListedAddressesOnly object`

        People who manage the list must open its settings page from a listed address.

        - `type: "listed_addresses_only"`

          default: listed_addresses_only

  - `BetaIPAllowlistEnforcementDisabled object`

    The organization's allowlist is not enforced.

    - `type: "disabled"`

      default: disabled

### Beta IP Allowlist Enforcement Disabled

- `BetaIPAllowlistEnforcementDisabled object`

  The organization's allowlist is not enforced.

  - `type: "disabled"`

    default: disabled

### Beta IP Allowlist Enforcement Enabled

- `BetaIPAllowlistEnforcementEnabled object`

  The organization's allowlist is enforced.

  - `type: "enabled"`

    default: enabled

  - `admin_access: BetaIPAllowlistAdminAccess`

    Whether people who manage the list may open its settings page from an address outside it, where that page is available. This does not exempt API keys.

    - `BetaIPAllowlistAdminAccessAnyAddress object`

      People who manage the list may open its settings page from any address.

      - `type: "any_address"`

        default: any_address

    - `BetaIPAllowlistAdminAccessListedAddressesOnly object`

      People who manage the list must open its settings page from a listed address.

      - `type: "listed_addresses_only"`

        default: listed_addresses_only

### Beta IP Allowlist Range Too Broad Error Details

- `BetaIPAllowlistRangeTooBroadErrorDetails object`

  - `error_code: "ip_allowlist_range_too_broad"`

  - `ip_range: string`

    The range, normalized.

  - `min_prefix_length: number`

    The shortest prefix accepted for the range's IP version.

### Beta IP Allowlist Too Many Changes Error Details

- `BetaIPAllowlistTooManyChangesErrorDetails object`

  - `added: number`

    The number of ranges the request adds.

  - `error_code: "ip_allowlist_too_many_changes"`

  - `max_changes: number`

    The most changes one request can make.

  - `removed: number`

    The number of ranges the request removes.

### Beta IP Allowlist Too Many Ranges Error Details

- `BetaIPAllowlistTooManyRangesErrorDetails object`

  - `error_code: "ip_allowlist_too_many_ranges"`

  - `max_ranges: number`

    The most ranges the list can hold.

### Beta IP Allowlist Version Mismatch Error Details

- `BetaIPAllowlistVersionMismatchErrorDetails object`

  - `error_code: "ip_allowlist_version_mismatch"`

### Beta IP Allowlist Would Lock Out Error Details

- `BetaIPAllowlistWouldLockOutErrorDetails object`

  - `current_ip: string`

    The address the request came from.

  - `error_code: "ip_allowlist_would_lock_out"`

## Errors

### ip_allowlist_cannot_remove_last_range

HTTP status 400

- `error_code: "ip_allowlist_cannot_remove_last_range"`

  The list cannot be empty while it is enforced. Add a range, or turn enforcement off first.

  - `details: BetaIPAllowlistCannotRemoveLastRangeErrorDetails`

    - `error_code: "ip_allowlist_cannot_remove_last_range"`

### ip_allowlist_duplicate_range

HTTP status 400

- `error_code: "ip_allowlist_duplicate_range"`

  Two elements of `ip_ranges` are the same network.

  - `details: BetaIPAllowlistDuplicateRangeErrorDetails`

    - `error_code: "ip_allowlist_duplicate_range"`

    - `ip_range: string`

      The network, normalized.

### ip_allowlist_range_too_broad

HTTP status 400

- `error_code: "ip_allowlist_range_too_broad"`

  A range the request adds is broader than the API accepts.

  - `details: BetaIPAllowlistRangeTooBroadErrorDetails`

    - `error_code: "ip_allowlist_range_too_broad"`

    - `ip_range: string`

      The range, normalized.

    - `min_prefix_length: number`

      The shortest prefix accepted for the range's IP version.

### ip_allowlist_too_many_changes

HTTP status 400

- `error_code: "ip_allowlist_too_many_changes"`

  The request adds and removes more ranges than one request can. Make the change over several requests.

  - `details: BetaIPAllowlistTooManyChangesErrorDetails`

    - `added: number`

      The number of ranges the request adds.

    - `error_code: "ip_allowlist_too_many_changes"`

    - `max_changes: number`

      The most changes one request can make.

    - `removed: number`

      The number of ranges the request removes.

### ip_allowlist_too_many_ranges

HTTP status 400

- `error_code: "ip_allowlist_too_many_ranges"`

  The list would grow past the most ranges it can hold.

  - `details: BetaIPAllowlistTooManyRangesErrorDetails`

    - `error_code: "ip_allowlist_too_many_ranges"`

    - `max_ranges: number`

      The most ranges the list can hold.

### ip_allowlist_would_lock_out

HTTP status 400

- `error_code: "ip_allowlist_would_lock_out"`

  The list is enforced, and the new list leaves out the address the request came from.

  - `details: BetaIPAllowlistWouldLockOutErrorDetails`

    - `current_ip: string`

      The address the request came from.

    - `error_code: "ip_allowlist_would_lock_out"`

### ip_allowlist_changes_disabled

HTTP status 403

- `error_code: "ip_allowlist_changes_disabled"`

  Anthropic sets this organization's IP allowlist, so only Anthropic support can change it.

  - `details: BetaIPAllowlistChangesDisabledErrorDetails`

    - `error_code: "ip_allowlist_changes_disabled"`

### ip_allowlist_busy

HTTP status 409

- `error_code: "ip_allowlist_busy"`

  Other changes to the organization were in progress, so nothing was saved. Repeat the request.

  - `details: BetaIPAllowlistBusyErrorDetails`

    - `error_code: "ip_allowlist_busy"`

### ip_allowlist_version_mismatch

HTTP status 409

- `error_code: "ip_allowlist_version_mismatch"`

  The list has changed since `ip_ranges_version` was read, so nothing was saved. Read the list again.

  - `details: BetaIPAllowlistVersionMismatchErrorDetails`

    - `error_code: "ip_allowlist_version_mismatch"`