---
title: Issuers
url: https://platform.claude.com/docs/en/api/beta/organization/federation/issuers
---

# Issuers

## Create Federation Issuer

**POST** `/v1/organizations/federation_issuers`

**Requires an OAuth access token with the `org:admin` scope**, from `ant auth login --scope org:admin` or a workload identity federation rule; Admin API keys are not accepted. See [Manage WIF with the Admin API](https://platform.claude.com/docs/en/manage-claude/wif-admin-api?sdk=http).

Register an OIDC issuer that Anthropic will trust for workload identity
federation in your organization.

The `jwks` field controls how the issuer's signing keys are obtained and
takes one of three shapes selected by `type`: `discovery` (resolve keys
through OIDC discovery), `explicit_url` (fetch keys from a fixed JWKS
URL), or `inline` (provide a static key set). When `jwks.type` is
`discovery` and no `discovery_base` is set, the issuer URL must be
publicly reachable over HTTPS so Anthropic can fetch the discovery
document; for `explicit_url` and `inline` modes the issuer URL is only
matched as the JWT's `iss` claim and is not fetched.

### Headers

- `"anthropic-version": optional string`

  The version of the Claude API you want to use.

  Read more about versioning and our version history [here](https://platform.claude.com/docs/en/api/versioning?sdk=http).

- `"anthropic-beta": optional array of AnthropicBeta`

  Optional header to specify the beta version(s) you want to use.

  - `string`

  - `"computer-use-2024-10-22"`

  - `"computer-use-2025-01-24"`

  - `"output-128k-2025-02-19"`

  - `"mcp-client-2025-04-04"`

  - `"mcp-client-2025-11-20"`

  - `"dev-full-thinking-2025-05-14"`

  - `"interleaved-thinking-2025-05-14"`

  - `"code-execution-2025-05-22"`

  - `"context-1m-2025-08-07"`

  - `"context-management-2025-06-27"`

  - `"model-context-window-exceeded-2025-08-26"`

  - `"fast-mode-2026-02-01"`

  - `"output-300k-2026-03-24"`

  - `"user-profiles-2026-03-24"`

  - `"user-profiles-2026-08-18"`

  - `"user-profiles-2026-09-04"`

  - `"advisor-tool-2026-03-01"`

  - `"managed-agents-2026-04-01"`

  - `"dreaming-2026-04-21"`

  - `"thinking-token-count-2026-05-13"`

  - `"server-side-fallback-2026-06-01"`

  - `"server-side-fallback-2026-07-01"`

  - `"fallback-credit-2026-06-01"`

  - `"fallback-credit-2026-07-01"`

  - `"agent-memory-2026-07-22"`

  - `"mid-conversation-tool-changes-2026-07-01"`

  - `"compact-2026-01-12"`

  - `"computer-use-2025-11-24"`

  - `"mcp-tunnels-2026-06-22"`

  - `"structured-outputs-2025-11-13"`

  - `"task-budgets-2026-03-13"`

  - `"thinking-display-updates-2026-08-18"`

  - `"mid-conversation-output-config-2026-07-01"`

  - `"thinking-binding-controls-2026-08-01"`

  - `"mid-conversation-system-clear-at-2026-08-21"`

  - `"compact-2026-09-04"`

  - `"inline-tools-2026-09-15"`

  - `"mcp-client-2026-09-15"`

  - `"ce-plugins-2026-09-01"`

  - `"spend-limit-reads-2026-09-26"`

  - `"telemetry-destinations-2026-08-11"`

  - `"webhooks-2026-10-07"`

  - `"admin-user-sign-out-2026-10-08"`

  - `"message-threads-2026-08-12"`

  - `"analytics-usage-cost-2026-08-24"`

  - `"experimental-claude-tag-2026-10-21"`

  - `"admin-ip-allowlist-2026-10-22"`

  - `"ce-claude-code-managed-settings-2026-10-06"`

  - `"ce-connectors-2026-09-16"`

  - `"ce-project-tags-2026-10-09"`

  - `"efs-2026-10-01"`

  - `"google-managed-data-controls-2026-09-01"`

  - `"mcp-client-2026-11-21"`

  - `"platform-efs-attestation-2026-11-05"`

  - `"resumption-2026-10-08"`

  - `"thinking-display-titles-2026-12-01"`

  - `"user-profiles-billing-2026-10-01"`

### Body parameters

- `issuer_url: string`

  The `iss` claim value to match against.

  minLength: 1

- `name: string`

  Slug identifier (lowercase, digits, hyphens). Unique within the organization; a duplicate name returns 409.

  minLength: 1, maxLength: 255

- `check_jti: optional boolean or null`

  Whether the jwt-bearer exchange enforces JTI single-use (replay protection) for tokens from this issuer. Defaults to true. Applies only to assertions carrying a `jti` claim; tokens without one are accepted without single-use enforcement.

- `jwks: optional BetaJWKSDiscovery or BetaJWKSExplicitURL or BetaJWKSInline`

  How signing keys are obtained. Defaults to OIDC discovery.

  - `BetaJWKSDiscovery object`

    JWKS via the issuer's OIDC discovery document.

    - `type: "discovery"`

    - `ca_cert_pem: optional string or null`

      Optional custom CA (PEM) for TLS verification of the JWKS fetch.

      maxLength: 8192

    - `discovery_base: optional string or null`

      Set when the discovery URL differs from `issuer_url`.

  - `BetaJWKSExplicitURL object`

    JWKS fetched from a fixed endpoint.

    - `type: "explicit_url"`

    - `url: string`

      JWKS endpoint.

      minLength: 1

    - `ca_cert_pem: optional string or null`

      Optional custom CA (PEM) for TLS verification of the JWKS fetch.

      maxLength: 8192

  - `BetaJWKSInline object`

    JWKS supplied directly; no network fetch.

    - `type: "inline"`

    - `keys: array of map[unknown]`

      Inline JWK objects.

      minItems: 1

- `max_jwt_lifetime_seconds: optional number or null`

  Maximum allowed iat→exp spread for assertions from this issuer (1-176400 seconds, i.e. up to 49h). Defaults to 3600 (1h). Assertions must carry both `iat` and `exp`; a missing `iat` is rejected.

  minimum: 1, maximum: 176400

### Returns

- `BetaFederationIssuer object`

  Registered external OIDC identity provider.

  Records an external IdP the organization trusts for the RFC 7523
  jwt-bearer grant. The `issuer_url` must match the JWT `iss` claim exactly.

  - `type: "federation_issuer"`

    default: federation_issuer

  - `id: string`

    Tagged ID of the federation issuer.

  - `archived_at: string or null`

    If set, all rules referencing this issuer reject token exchange.

    format: date-time

  - `archived_by_actor_id: string or null`

    Tagged ID (`user_`/`svac_`) of the actor that archived this issuer.

  - `check_jti: boolean`

    Whether the jwt-bearer exchange enforces JTI single-use (replay protection) for tokens from this issuer. Applies only to assertions carrying a `jti` claim; tokens without one are accepted without single-use enforcement.

  - `created_at: string`

    When this issuer was created.

    format: date-time

  - `created_by_actor_id: string or null`

    Tagged ID (`user_`/`svac_`) of the actor that created this issuer.

  - `issuer_url: string`

    The `iss` claim value. Incoming JWTs must match exactly.

  - `jwks: BetaJWKSDiscovery or BetaJWKSExplicitURL or BetaJWKSInline`

    How signing keys are obtained for signature verification.

    - `BetaJWKSDiscovery object`

      JWKS via the issuer's OIDC discovery document.

      - `type: "discovery"`

      - `ca_cert_pem: optional string or null`

        Optional custom CA (PEM) for TLS verification of the JWKS fetch.

        maxLength: 8192

      - `discovery_base: optional string or null`

        Set when the discovery URL differs from `issuer_url`.

    - `BetaJWKSExplicitURL object`

      JWKS fetched from a fixed endpoint.

      - `type: "explicit_url"`

      - `url: string`

        JWKS endpoint.

        minLength: 1

      - `ca_cert_pem: optional string or null`

        Optional custom CA (PEM) for TLS verification of the JWKS fetch.

        maxLength: 8192

    - `BetaJWKSInline object`

      JWKS supplied directly; no network fetch.

      - `type: "inline"`

      - `keys: array of map[unknown]`

        Inline JWK objects.

        minItems: 1

  - `jwks_polling_disabled_at: string or null`

    If set, Anthropic's JWKS poller has paused polling for this issuer after repeated fetch failures. Re-enable by sending `jwks_polling_disabled: false` via the issuer update endpoint (POST) once the upstream JWKS endpoint is fixed. You may need a Console session for this if the issuer backs a rule with any scope other than `workspace:developer` or `workspace:inference`. See [Permissions and constraints](https://platform.claude.com/docs/en/manage-claude/wif-admin-api?sdk=http#permissions-and-constraints).

    format: date-time

  - `max_jwt_lifetime_seconds: number`

    Maximum allowed iat→exp spread for assertions from this issuer (1-176400 seconds, i.e. up to 49h). Assertions must carry both `iat` and `exp`; a missing `iat` is rejected.

  - `name: string`

    Admin-chosen slug identifier.

  - `poll_status: BetaFederationIssuerPollStatus or null`

    Live state of Anthropic's JWKS polling for this issuer. Populated on both single-issuer retrieval and list responses, including archived issuers. Typically null for inline-key issuers (no polling), or when poll status is temporarily unavailable or polling has not started yet.

    - `consecutive_failures: number`

      Consecutive fetch failures since the last success.

    - `last_fetched_at: string or null`

      When the last successful fetch completed.

      format: date-time

    - `next_poll_at: string or null`

      When the next fetch is scheduled. Null if paused.

      format: date-time

  - `updated_at: string`

    When this issuer was last updated.

    format: date-time

  - `updated_by_actor_id: string or null`

    Tagged ID (`user_`/`svac_`) of the actor that last updated this issuer.

### Errors

Any method can also return the general [HTTP errors](https://platform.claude.com/docs/en/api/errors?sdk=http).

Each code below is the value of `error.details.error_code` in the response body.

- `sandbox_egress_restricted` (HTTP status 403)

  The request came from a Claude sandbox with restricted network access, which is not allowed to make this request. Send it from outside the sandbox, or from a sandbox with unrestricted network access.

### Example

```bash
curl https://api.anthropic.com/v1/organizations/federation_issuers \
    -H 'Content-Type: application/json' \
    -H 'anthropic-version: 2026-10-21' \
    -H "Authorization: Bearer $ANTHROPIC_API_KEY" \
    -d '{
          "issuer_url": "https://token.actions.githubusercontent.com",
          "name": "github-actions"
        }'
```

#### Response (200)

```json
{
  "id": "fdis_01SDCCSbTxrXDpWc1phhtcfK",
  "archived_at": "2019-12-27T18:11:19.117Z",
  "archived_by_actor_id": "archived_by_actor_id",
  "check_jti": true,
  "created_at": "2024-10-30T23:58:27.427722Z",
  "created_by_actor_id": "created_by_actor_id",
  "issuer_url": "https://token.actions.githubusercontent.com",
  "jwks": {
    "type": "discovery",
    "ca_cert_pem": "ca_cert_pem",
    "discovery_base": "discovery_base"
  },
  "jwks_polling_disabled_at": "2019-12-27T18:11:19.117Z",
  "max_jwt_lifetime_seconds": 0,
  "name": "github-actions",
  "poll_status": {
    "consecutive_failures": 0,
    "last_fetched_at": "2019-12-27T18:11:19.117Z",
    "next_poll_at": "2019-12-27T18:11:19.117Z"
  },
  "type": "federation_issuer",
  "updated_at": "2024-10-30T23:58:27.427722Z",
  "updated_by_actor_id": "updated_by_actor_id"
}
```

## List Federation Issuers

**GET** `/v1/organizations/federation_issuers`

**Requires an OAuth access token with the `org:admin` scope**, from `ant auth login --scope org:admin` or a workload identity federation rule; Admin API keys are not accepted. See [Manage WIF with the Admin API](https://platform.claude.com/docs/en/manage-claude/wif-admin-api?sdk=http).

List federation issuers in your organization.

Archived issuers are excluded unless `include_archived=true`.

### Query parameters

- `include_archived: optional boolean`

  Include archived resources. Defaults to false.

  default: false

- `limit: optional number`

  Number of results per page.

  default: 20, minimum: 1, maximum: 100

- `page: optional string`

  Opaque cursor from a previous response's `next_page`.

### Headers

- `"anthropic-version": optional string`

  The version of the Claude API you want to use.

  Read more about versioning and our version history [here](https://platform.claude.com/docs/en/api/versioning?sdk=http).

- `"anthropic-beta": optional array of AnthropicBeta`

  Optional header to specify the beta version(s) you want to use.

  - `string`

  - `"computer-use-2024-10-22"`

  - `"computer-use-2025-01-24"`

  - `"output-128k-2025-02-19"`

  - `"mcp-client-2025-04-04"`

  - `"mcp-client-2025-11-20"`

  - `"dev-full-thinking-2025-05-14"`

  - `"interleaved-thinking-2025-05-14"`

  - `"code-execution-2025-05-22"`

  - `"context-1m-2025-08-07"`

  - `"context-management-2025-06-27"`

  - `"model-context-window-exceeded-2025-08-26"`

  - `"fast-mode-2026-02-01"`

  - `"output-300k-2026-03-24"`

  - `"user-profiles-2026-03-24"`

  - `"user-profiles-2026-08-18"`

  - `"user-profiles-2026-09-04"`

  - `"advisor-tool-2026-03-01"`

  - `"managed-agents-2026-04-01"`

  - `"dreaming-2026-04-21"`

  - `"thinking-token-count-2026-05-13"`

  - `"server-side-fallback-2026-06-01"`

  - `"server-side-fallback-2026-07-01"`

  - `"fallback-credit-2026-06-01"`

  - `"fallback-credit-2026-07-01"`

  - `"agent-memory-2026-07-22"`

  - `"mid-conversation-tool-changes-2026-07-01"`

  - `"compact-2026-01-12"`

  - `"computer-use-2025-11-24"`

  - `"mcp-tunnels-2026-06-22"`

  - `"structured-outputs-2025-11-13"`

  - `"task-budgets-2026-03-13"`

  - `"thinking-display-updates-2026-08-18"`

  - `"mid-conversation-output-config-2026-07-01"`

  - `"thinking-binding-controls-2026-08-01"`

  - `"mid-conversation-system-clear-at-2026-08-21"`

  - `"compact-2026-09-04"`

  - `"inline-tools-2026-09-15"`

  - `"mcp-client-2026-09-15"`

  - `"ce-plugins-2026-09-01"`

  - `"spend-limit-reads-2026-09-26"`

  - `"telemetry-destinations-2026-08-11"`

  - `"webhooks-2026-10-07"`

  - `"admin-user-sign-out-2026-10-08"`

  - `"message-threads-2026-08-12"`

  - `"analytics-usage-cost-2026-08-24"`

  - `"experimental-claude-tag-2026-10-21"`

  - `"admin-ip-allowlist-2026-10-22"`

  - `"ce-claude-code-managed-settings-2026-10-06"`

  - `"ce-connectors-2026-09-16"`

  - `"ce-project-tags-2026-10-09"`

  - `"efs-2026-10-01"`

  - `"google-managed-data-controls-2026-09-01"`

  - `"mcp-client-2026-11-21"`

  - `"platform-efs-attestation-2026-11-05"`

  - `"resumption-2026-10-08"`

  - `"thinking-display-titles-2026-12-01"`

  - `"user-profiles-billing-2026-10-01"`

### Returns

- `data: array of BetaFederationIssuer`

  - `type: "federation_issuer"`

    default: federation_issuer

  - `id: string`

    Tagged ID of the federation issuer.

  - `archived_at: string or null`

    If set, all rules referencing this issuer reject token exchange.

    format: date-time

  - `archived_by_actor_id: string or null`

    Tagged ID (`user_`/`svac_`) of the actor that archived this issuer.

  - `check_jti: boolean`

    Whether the jwt-bearer exchange enforces JTI single-use (replay protection) for tokens from this issuer. Applies only to assertions carrying a `jti` claim; tokens without one are accepted without single-use enforcement.

  - `created_at: string`

    When this issuer was created.

    format: date-time

  - `created_by_actor_id: string or null`

    Tagged ID (`user_`/`svac_`) of the actor that created this issuer.

  - `issuer_url: string`

    The `iss` claim value. Incoming JWTs must match exactly.

  - `jwks: BetaJWKSDiscovery or BetaJWKSExplicitURL or BetaJWKSInline`

    How signing keys are obtained for signature verification.

    - `BetaJWKSDiscovery object`

      JWKS via the issuer's OIDC discovery document.

      - `type: "discovery"`

      - `ca_cert_pem: optional string or null`

        Optional custom CA (PEM) for TLS verification of the JWKS fetch.

        maxLength: 8192

      - `discovery_base: optional string or null`

        Set when the discovery URL differs from `issuer_url`.

    - `BetaJWKSExplicitURL object`

      JWKS fetched from a fixed endpoint.

      - `type: "explicit_url"`

      - `url: string`

        JWKS endpoint.

        minLength: 1

      - `ca_cert_pem: optional string or null`

        Optional custom CA (PEM) for TLS verification of the JWKS fetch.

        maxLength: 8192

    - `BetaJWKSInline object`

      JWKS supplied directly; no network fetch.

      - `type: "inline"`

      - `keys: array of map[unknown]`

        Inline JWK objects.

        minItems: 1

  - `jwks_polling_disabled_at: string or null`

    If set, Anthropic's JWKS poller has paused polling for this issuer after repeated fetch failures. Re-enable by sending `jwks_polling_disabled: false` via the issuer update endpoint (POST) once the upstream JWKS endpoint is fixed. You may need a Console session for this if the issuer backs a rule with any scope other than `workspace:developer` or `workspace:inference`. See [Permissions and constraints](https://platform.claude.com/docs/en/manage-claude/wif-admin-api?sdk=http#permissions-and-constraints).

    format: date-time

  - `max_jwt_lifetime_seconds: number`

    Maximum allowed iat→exp spread for assertions from this issuer (1-176400 seconds, i.e. up to 49h). Assertions must carry both `iat` and `exp`; a missing `iat` is rejected.

  - `name: string`

    Admin-chosen slug identifier.

  - `poll_status: BetaFederationIssuerPollStatus or null`

    Live state of Anthropic's JWKS polling for this issuer. Populated on both single-issuer retrieval and list responses, including archived issuers. Typically null for inline-key issuers (no polling), or when poll status is temporarily unavailable or polling has not started yet.

    - `consecutive_failures: number`

      Consecutive fetch failures since the last success.

    - `last_fetched_at: string or null`

      When the last successful fetch completed.

      format: date-time

    - `next_poll_at: string or null`

      When the next fetch is scheduled. Null if paused.

      format: date-time

  - `updated_at: string`

    When this issuer was last updated.

    format: date-time

  - `updated_by_actor_id: string or null`

    Tagged ID (`user_`/`svac_`) of the actor that last updated this issuer.

- `next_page: string or null`

  Opaque cursor for the next page, or null if no more results.

### Example

```bash
curl https://api.anthropic.com/v1/organizations/federation_issuers \
    -H 'anthropic-version: 2026-10-21' \
    -H "Authorization: Bearer $ANTHROPIC_API_KEY"
```

#### Response (200)

```json
{
  "data": [
    {
      "id": "fdis_01SDCCSbTxrXDpWc1phhtcfK",
      "archived_at": "2019-12-27T18:11:19.117Z",
      "archived_by_actor_id": "archived_by_actor_id",
      "check_jti": true,
      "created_at": "2024-10-30T23:58:27.427722Z",
      "created_by_actor_id": "created_by_actor_id",
      "issuer_url": "https://token.actions.githubusercontent.com",
      "jwks": {
        "type": "discovery",
        "ca_cert_pem": "ca_cert_pem",
        "discovery_base": "discovery_base"
      },
      "jwks_polling_disabled_at": "2019-12-27T18:11:19.117Z",
      "max_jwt_lifetime_seconds": 0,
      "name": "github-actions",
      "poll_status": {
        "consecutive_failures": 0,
        "last_fetched_at": "2019-12-27T18:11:19.117Z",
        "next_poll_at": "2019-12-27T18:11:19.117Z"
      },
      "type": "federation_issuer",
      "updated_at": "2024-10-30T23:58:27.427722Z",
      "updated_by_actor_id": "updated_by_actor_id"
    }
  ],
  "next_page": "next_page"
}
```

## Get Federation Issuer

**GET** `/v1/organizations/federation_issuers/{federation_issuer_id}`

**Requires an OAuth access token with the `org:admin` scope**, from `ant auth login --scope org:admin` or a workload identity federation rule; Admin API keys are not accepted. See [Manage WIF with the Admin API](https://platform.claude.com/docs/en/manage-claude/wif-admin-api?sdk=http).

Retrieve a federation issuer by its ID (`fdis_...`).

### Path parameters

- `federation_issuer_id: string`

  ID of the federation issuer.

### Headers

- `"anthropic-version": optional string`

  The version of the Claude API you want to use.

  Read more about versioning and our version history [here](https://platform.claude.com/docs/en/api/versioning?sdk=http).

- `"anthropic-beta": optional array of AnthropicBeta`

  Optional header to specify the beta version(s) you want to use.

  - `string`

  - `"computer-use-2024-10-22"`

  - `"computer-use-2025-01-24"`

  - `"output-128k-2025-02-19"`

  - `"mcp-client-2025-04-04"`

  - `"mcp-client-2025-11-20"`

  - `"dev-full-thinking-2025-05-14"`

  - `"interleaved-thinking-2025-05-14"`

  - `"code-execution-2025-05-22"`

  - `"context-1m-2025-08-07"`

  - `"context-management-2025-06-27"`

  - `"model-context-window-exceeded-2025-08-26"`

  - `"fast-mode-2026-02-01"`

  - `"output-300k-2026-03-24"`

  - `"user-profiles-2026-03-24"`

  - `"user-profiles-2026-08-18"`

  - `"user-profiles-2026-09-04"`

  - `"advisor-tool-2026-03-01"`

  - `"managed-agents-2026-04-01"`

  - `"dreaming-2026-04-21"`

  - `"thinking-token-count-2026-05-13"`

  - `"server-side-fallback-2026-06-01"`

  - `"server-side-fallback-2026-07-01"`

  - `"fallback-credit-2026-06-01"`

  - `"fallback-credit-2026-07-01"`

  - `"agent-memory-2026-07-22"`

  - `"mid-conversation-tool-changes-2026-07-01"`

  - `"compact-2026-01-12"`

  - `"computer-use-2025-11-24"`

  - `"mcp-tunnels-2026-06-22"`

  - `"structured-outputs-2025-11-13"`

  - `"task-budgets-2026-03-13"`

  - `"thinking-display-updates-2026-08-18"`

  - `"mid-conversation-output-config-2026-07-01"`

  - `"thinking-binding-controls-2026-08-01"`

  - `"mid-conversation-system-clear-at-2026-08-21"`

  - `"compact-2026-09-04"`

  - `"inline-tools-2026-09-15"`

  - `"mcp-client-2026-09-15"`

  - `"ce-plugins-2026-09-01"`

  - `"spend-limit-reads-2026-09-26"`

  - `"telemetry-destinations-2026-08-11"`

  - `"webhooks-2026-10-07"`

  - `"admin-user-sign-out-2026-10-08"`

  - `"message-threads-2026-08-12"`

  - `"analytics-usage-cost-2026-08-24"`

  - `"experimental-claude-tag-2026-10-21"`

  - `"admin-ip-allowlist-2026-10-22"`

  - `"ce-claude-code-managed-settings-2026-10-06"`

  - `"ce-connectors-2026-09-16"`

  - `"ce-project-tags-2026-10-09"`

  - `"efs-2026-10-01"`

  - `"google-managed-data-controls-2026-09-01"`

  - `"mcp-client-2026-11-21"`

  - `"platform-efs-attestation-2026-11-05"`

  - `"resumption-2026-10-08"`

  - `"thinking-display-titles-2026-12-01"`

  - `"user-profiles-billing-2026-10-01"`

### Returns

- `BetaFederationIssuer object`

  Registered external OIDC identity provider.

  Records an external IdP the organization trusts for the RFC 7523
  jwt-bearer grant. The `issuer_url` must match the JWT `iss` claim exactly.

  - `type: "federation_issuer"`

    default: federation_issuer

  - `id: string`

    Tagged ID of the federation issuer.

  - `archived_at: string or null`

    If set, all rules referencing this issuer reject token exchange.

    format: date-time

  - `archived_by_actor_id: string or null`

    Tagged ID (`user_`/`svac_`) of the actor that archived this issuer.

  - `check_jti: boolean`

    Whether the jwt-bearer exchange enforces JTI single-use (replay protection) for tokens from this issuer. Applies only to assertions carrying a `jti` claim; tokens without one are accepted without single-use enforcement.

  - `created_at: string`

    When this issuer was created.

    format: date-time

  - `created_by_actor_id: string or null`

    Tagged ID (`user_`/`svac_`) of the actor that created this issuer.

  - `issuer_url: string`

    The `iss` claim value. Incoming JWTs must match exactly.

  - `jwks: BetaJWKSDiscovery or BetaJWKSExplicitURL or BetaJWKSInline`

    How signing keys are obtained for signature verification.

    - `BetaJWKSDiscovery object`

      JWKS via the issuer's OIDC discovery document.

      - `type: "discovery"`

      - `ca_cert_pem: optional string or null`

        Optional custom CA (PEM) for TLS verification of the JWKS fetch.

        maxLength: 8192

      - `discovery_base: optional string or null`

        Set when the discovery URL differs from `issuer_url`.

    - `BetaJWKSExplicitURL object`

      JWKS fetched from a fixed endpoint.

      - `type: "explicit_url"`

      - `url: string`

        JWKS endpoint.

        minLength: 1

      - `ca_cert_pem: optional string or null`

        Optional custom CA (PEM) for TLS verification of the JWKS fetch.

        maxLength: 8192

    - `BetaJWKSInline object`

      JWKS supplied directly; no network fetch.

      - `type: "inline"`

      - `keys: array of map[unknown]`

        Inline JWK objects.

        minItems: 1

  - `jwks_polling_disabled_at: string or null`

    If set, Anthropic's JWKS poller has paused polling for this issuer after repeated fetch failures. Re-enable by sending `jwks_polling_disabled: false` via the issuer update endpoint (POST) once the upstream JWKS endpoint is fixed. You may need a Console session for this if the issuer backs a rule with any scope other than `workspace:developer` or `workspace:inference`. See [Permissions and constraints](https://platform.claude.com/docs/en/manage-claude/wif-admin-api?sdk=http#permissions-and-constraints).

    format: date-time

  - `max_jwt_lifetime_seconds: number`

    Maximum allowed iat→exp spread for assertions from this issuer (1-176400 seconds, i.e. up to 49h). Assertions must carry both `iat` and `exp`; a missing `iat` is rejected.

  - `name: string`

    Admin-chosen slug identifier.

  - `poll_status: BetaFederationIssuerPollStatus or null`

    Live state of Anthropic's JWKS polling for this issuer. Populated on both single-issuer retrieval and list responses, including archived issuers. Typically null for inline-key issuers (no polling), or when poll status is temporarily unavailable or polling has not started yet.

    - `consecutive_failures: number`

      Consecutive fetch failures since the last success.

    - `last_fetched_at: string or null`

      When the last successful fetch completed.

      format: date-time

    - `next_poll_at: string or null`

      When the next fetch is scheduled. Null if paused.

      format: date-time

  - `updated_at: string`

    When this issuer was last updated.

    format: date-time

  - `updated_by_actor_id: string or null`

    Tagged ID (`user_`/`svac_`) of the actor that last updated this issuer.

### Example

```bash
curl https://api.anthropic.com/v1/organizations/federation_issuers/$FEDERATION_ISSUER_ID \
    -H 'anthropic-version: 2026-10-21' \
    -H "Authorization: Bearer $ANTHROPIC_API_KEY"
```

#### Response (200)

```json
{
  "id": "fdis_01SDCCSbTxrXDpWc1phhtcfK",
  "archived_at": "2019-12-27T18:11:19.117Z",
  "archived_by_actor_id": "archived_by_actor_id",
  "check_jti": true,
  "created_at": "2024-10-30T23:58:27.427722Z",
  "created_by_actor_id": "created_by_actor_id",
  "issuer_url": "https://token.actions.githubusercontent.com",
  "jwks": {
    "type": "discovery",
    "ca_cert_pem": "ca_cert_pem",
    "discovery_base": "discovery_base"
  },
  "jwks_polling_disabled_at": "2019-12-27T18:11:19.117Z",
  "max_jwt_lifetime_seconds": 0,
  "name": "github-actions",
  "poll_status": {
    "consecutive_failures": 0,
    "last_fetched_at": "2019-12-27T18:11:19.117Z",
    "next_poll_at": "2019-12-27T18:11:19.117Z"
  },
  "type": "federation_issuer",
  "updated_at": "2024-10-30T23:58:27.427722Z",
  "updated_by_actor_id": "updated_by_actor_id"
}
```

## Update Federation Issuer

**POST** `/v1/organizations/federation_issuers/{federation_issuer_id}`

**Requires an OAuth access token with the `org:admin` scope**, from `ant auth login --scope org:admin` or a workload identity federation rule; Admin API keys are not accepted. See [Manage WIF with the Admin API](https://platform.claude.com/docs/en/manage-claude/wif-admin-api?sdk=http).

Partially update a federation issuer.

Setting `jwks` replaces the full JWKS shape at once. Archived issuers
cannot be updated; this returns 400. Create a new issuer instead.

To update an issuer that backs a rule with a scope other than
`workspace:developer` or `workspace:inference`, you may need a Console
session. See [Permissions and
constraints](https://platform.claude.com/docs/en/manage-claude/wif-admin-api?sdk=http#permissions-and-constraints).

### Path parameters

- `federation_issuer_id: string`

  ID of the federation issuer to update.

### Headers

- `"anthropic-version": optional string`

  The version of the Claude API you want to use.

  Read more about versioning and our version history [here](https://platform.claude.com/docs/en/api/versioning?sdk=http).

- `"anthropic-beta": optional array of AnthropicBeta`

  Optional header to specify the beta version(s) you want to use.

  - `string`

  - `"computer-use-2024-10-22"`

  - `"computer-use-2025-01-24"`

  - `"output-128k-2025-02-19"`

  - `"mcp-client-2025-04-04"`

  - `"mcp-client-2025-11-20"`

  - `"dev-full-thinking-2025-05-14"`

  - `"interleaved-thinking-2025-05-14"`

  - `"code-execution-2025-05-22"`

  - `"context-1m-2025-08-07"`

  - `"context-management-2025-06-27"`

  - `"model-context-window-exceeded-2025-08-26"`

  - `"fast-mode-2026-02-01"`

  - `"output-300k-2026-03-24"`

  - `"user-profiles-2026-03-24"`

  - `"user-profiles-2026-08-18"`

  - `"user-profiles-2026-09-04"`

  - `"advisor-tool-2026-03-01"`

  - `"managed-agents-2026-04-01"`

  - `"dreaming-2026-04-21"`

  - `"thinking-token-count-2026-05-13"`

  - `"server-side-fallback-2026-06-01"`

  - `"server-side-fallback-2026-07-01"`

  - `"fallback-credit-2026-06-01"`

  - `"fallback-credit-2026-07-01"`

  - `"agent-memory-2026-07-22"`

  - `"mid-conversation-tool-changes-2026-07-01"`

  - `"compact-2026-01-12"`

  - `"computer-use-2025-11-24"`

  - `"mcp-tunnels-2026-06-22"`

  - `"structured-outputs-2025-11-13"`

  - `"task-budgets-2026-03-13"`

  - `"thinking-display-updates-2026-08-18"`

  - `"mid-conversation-output-config-2026-07-01"`

  - `"thinking-binding-controls-2026-08-01"`

  - `"mid-conversation-system-clear-at-2026-08-21"`

  - `"compact-2026-09-04"`

  - `"inline-tools-2026-09-15"`

  - `"mcp-client-2026-09-15"`

  - `"ce-plugins-2026-09-01"`

  - `"spend-limit-reads-2026-09-26"`

  - `"telemetry-destinations-2026-08-11"`

  - `"webhooks-2026-10-07"`

  - `"admin-user-sign-out-2026-10-08"`

  - `"message-threads-2026-08-12"`

  - `"analytics-usage-cost-2026-08-24"`

  - `"experimental-claude-tag-2026-10-21"`

  - `"admin-ip-allowlist-2026-10-22"`

  - `"ce-claude-code-managed-settings-2026-10-06"`

  - `"ce-connectors-2026-09-16"`

  - `"ce-project-tags-2026-10-09"`

  - `"efs-2026-10-01"`

  - `"google-managed-data-controls-2026-09-01"`

  - `"mcp-client-2026-11-21"`

  - `"platform-efs-attestation-2026-11-05"`

  - `"resumption-2026-10-08"`

  - `"thinking-display-titles-2026-12-01"`

  - `"user-profiles-billing-2026-10-01"`

### Body parameters

- `check_jti: optional boolean or null`

  Whether the jwt-bearer exchange enforces JTI single-use (replay protection) for tokens from this issuer. Applies only to assertions carrying a `jti` claim; tokens without one are accepted without single-use enforcement.

- `issuer_url: optional string or null`

  Replaces the `iss` claim value to match against. For discovery-mode issuers without a `discovery_base`, this is also the URL Anthropic fetches the OIDC discovery document and signing keys from, so changing it repoints the JWKS source. Changing the issuer URL to a well-known shared platform is rejected while any live rule under this issuer would not constrain tenant identity.

  minLength: 1

- `jwks: optional BetaJWKSDiscovery or BetaJWKSExplicitURL or BetaJWKSInline or null`

  Replaces the entire JWKS configuration.

  - `BetaJWKSDiscovery object`

    JWKS via the issuer's OIDC discovery document.

    - `type: "discovery"`

    - `ca_cert_pem: optional string or null`

      Optional custom CA (PEM) for TLS verification of the JWKS fetch.

      maxLength: 8192

    - `discovery_base: optional string or null`

      Set when the discovery URL differs from `issuer_url`.

  - `BetaJWKSExplicitURL object`

    JWKS fetched from a fixed endpoint.

    - `type: "explicit_url"`

    - `url: string`

      JWKS endpoint.

      minLength: 1

    - `ca_cert_pem: optional string or null`

      Optional custom CA (PEM) for TLS verification of the JWKS fetch.

      maxLength: 8192

  - `BetaJWKSInline object`

    JWKS supplied directly; no network fetch.

    - `type: "inline"`

    - `keys: array of map[unknown]`

      Inline JWK objects.

      minItems: 1

- `jwks_polling_disabled: optional boolean or null`

  Only `false` is accepted, to re-enable polling after the system pauses it. Polling is paused automatically; sending `true` is rejected.

- `max_jwt_lifetime_seconds: optional number or null`

  Maximum allowed iat→exp spread for assertions from this issuer (1-176400 seconds, i.e. up to 49h). Assertions must carry both `iat` and `exp`; a missing `iat` is rejected.

  minimum: 1, maximum: 176400

- `name: optional string or null`

  Replaces the slug identifier (lowercase, digits, hyphens). Unique within the organization; a duplicate name returns 409.

  minLength: 1, maxLength: 255

### Returns

- `BetaFederationIssuer object`

  Registered external OIDC identity provider.

  Records an external IdP the organization trusts for the RFC 7523
  jwt-bearer grant. The `issuer_url` must match the JWT `iss` claim exactly.

  - `type: "federation_issuer"`

    default: federation_issuer

  - `id: string`

    Tagged ID of the federation issuer.

  - `archived_at: string or null`

    If set, all rules referencing this issuer reject token exchange.

    format: date-time

  - `archived_by_actor_id: string or null`

    Tagged ID (`user_`/`svac_`) of the actor that archived this issuer.

  - `check_jti: boolean`

    Whether the jwt-bearer exchange enforces JTI single-use (replay protection) for tokens from this issuer. Applies only to assertions carrying a `jti` claim; tokens without one are accepted without single-use enforcement.

  - `created_at: string`

    When this issuer was created.

    format: date-time

  - `created_by_actor_id: string or null`

    Tagged ID (`user_`/`svac_`) of the actor that created this issuer.

  - `issuer_url: string`

    The `iss` claim value. Incoming JWTs must match exactly.

  - `jwks: BetaJWKSDiscovery or BetaJWKSExplicitURL or BetaJWKSInline`

    How signing keys are obtained for signature verification.

    - `BetaJWKSDiscovery object`

      JWKS via the issuer's OIDC discovery document.

      - `type: "discovery"`

      - `ca_cert_pem: optional string or null`

        Optional custom CA (PEM) for TLS verification of the JWKS fetch.

        maxLength: 8192

      - `discovery_base: optional string or null`

        Set when the discovery URL differs from `issuer_url`.

    - `BetaJWKSExplicitURL object`

      JWKS fetched from a fixed endpoint.

      - `type: "explicit_url"`

      - `url: string`

        JWKS endpoint.

        minLength: 1

      - `ca_cert_pem: optional string or null`

        Optional custom CA (PEM) for TLS verification of the JWKS fetch.

        maxLength: 8192

    - `BetaJWKSInline object`

      JWKS supplied directly; no network fetch.

      - `type: "inline"`

      - `keys: array of map[unknown]`

        Inline JWK objects.

        minItems: 1

  - `jwks_polling_disabled_at: string or null`

    If set, Anthropic's JWKS poller has paused polling for this issuer after repeated fetch failures. Re-enable by sending `jwks_polling_disabled: false` via the issuer update endpoint (POST) once the upstream JWKS endpoint is fixed. You may need a Console session for this if the issuer backs a rule with any scope other than `workspace:developer` or `workspace:inference`. See [Permissions and constraints](https://platform.claude.com/docs/en/manage-claude/wif-admin-api?sdk=http#permissions-and-constraints).

    format: date-time

  - `max_jwt_lifetime_seconds: number`

    Maximum allowed iat→exp spread for assertions from this issuer (1-176400 seconds, i.e. up to 49h). Assertions must carry both `iat` and `exp`; a missing `iat` is rejected.

  - `name: string`

    Admin-chosen slug identifier.

  - `poll_status: BetaFederationIssuerPollStatus or null`

    Live state of Anthropic's JWKS polling for this issuer. Populated on both single-issuer retrieval and list responses, including archived issuers. Typically null for inline-key issuers (no polling), or when poll status is temporarily unavailable or polling has not started yet.

    - `consecutive_failures: number`

      Consecutive fetch failures since the last success.

    - `last_fetched_at: string or null`

      When the last successful fetch completed.

      format: date-time

    - `next_poll_at: string or null`

      When the next fetch is scheduled. Null if paused.

      format: date-time

  - `updated_at: string`

    When this issuer was last updated.

    format: date-time

  - `updated_by_actor_id: string or null`

    Tagged ID (`user_`/`svac_`) of the actor that last updated this issuer.

### Errors

Any method can also return the general [HTTP errors](https://platform.claude.com/docs/en/api/errors?sdk=http).

Each code below is the value of `error.details.error_code` in the response body.

- `sandbox_egress_restricted` (HTTP status 403)

  The request came from a Claude sandbox with restricted network access, which is not allowed to make this request. Send it from outside the sandbox, or from a sandbox with unrestricted network access.

### Example

```bash
curl https://api.anthropic.com/v1/organizations/federation_issuers/$FEDERATION_ISSUER_ID \
    -H 'Content-Type: application/json' \
    -H 'anthropic-version: 2026-10-21' \
    -H "Authorization: Bearer $ANTHROPIC_API_KEY" \
    -d '{}'
```

#### Response (200)

```json
{
  "id": "fdis_01SDCCSbTxrXDpWc1phhtcfK",
  "archived_at": "2019-12-27T18:11:19.117Z",
  "archived_by_actor_id": "archived_by_actor_id",
  "check_jti": true,
  "created_at": "2024-10-30T23:58:27.427722Z",
  "created_by_actor_id": "created_by_actor_id",
  "issuer_url": "https://token.actions.githubusercontent.com",
  "jwks": {
    "type": "discovery",
    "ca_cert_pem": "ca_cert_pem",
    "discovery_base": "discovery_base"
  },
  "jwks_polling_disabled_at": "2019-12-27T18:11:19.117Z",
  "max_jwt_lifetime_seconds": 0,
  "name": "github-actions",
  "poll_status": {
    "consecutive_failures": 0,
    "last_fetched_at": "2019-12-27T18:11:19.117Z",
    "next_poll_at": "2019-12-27T18:11:19.117Z"
  },
  "type": "federation_issuer",
  "updated_at": "2024-10-30T23:58:27.427722Z",
  "updated_by_actor_id": "updated_by_actor_id"
}
```

## Archive Federation Issuer

**POST** `/v1/organizations/federation_issuers/{federation_issuer_id}/archive`

**Requires an OAuth access token with the `org:admin` scope**, from `ant auth login --scope org:admin` or a workload identity federation rule; Admin API keys are not accepted. See [Manage WIF with the Admin API](https://platform.claude.com/docs/en/manage-claude/wif-admin-api?sdk=http).

Archive a federation issuer.

Idempotent; re-archiving returns the issuer with its original
`archived_at`. Rejected with 400 if any live (non-archived) federation
rule still references the issuer; archive those rules first (a rule's
issuer cannot be changed), or recreate them against another issuer.

### Path parameters

- `federation_issuer_id: string`

  ID of the federation issuer to archive.

### Headers

- `"anthropic-version": optional string`

  The version of the Claude API you want to use.

  Read more about versioning and our version history [here](https://platform.claude.com/docs/en/api/versioning?sdk=http).

- `"anthropic-beta": optional array of AnthropicBeta`

  Optional header to specify the beta version(s) you want to use.

  - `string`

  - `"computer-use-2024-10-22"`

  - `"computer-use-2025-01-24"`

  - `"output-128k-2025-02-19"`

  - `"mcp-client-2025-04-04"`

  - `"mcp-client-2025-11-20"`

  - `"dev-full-thinking-2025-05-14"`

  - `"interleaved-thinking-2025-05-14"`

  - `"code-execution-2025-05-22"`

  - `"context-1m-2025-08-07"`

  - `"context-management-2025-06-27"`

  - `"model-context-window-exceeded-2025-08-26"`

  - `"fast-mode-2026-02-01"`

  - `"output-300k-2026-03-24"`

  - `"user-profiles-2026-03-24"`

  - `"user-profiles-2026-08-18"`

  - `"user-profiles-2026-09-04"`

  - `"advisor-tool-2026-03-01"`

  - `"managed-agents-2026-04-01"`

  - `"dreaming-2026-04-21"`

  - `"thinking-token-count-2026-05-13"`

  - `"server-side-fallback-2026-06-01"`

  - `"server-side-fallback-2026-07-01"`

  - `"fallback-credit-2026-06-01"`

  - `"fallback-credit-2026-07-01"`

  - `"agent-memory-2026-07-22"`

  - `"mid-conversation-tool-changes-2026-07-01"`

  - `"compact-2026-01-12"`

  - `"computer-use-2025-11-24"`

  - `"mcp-tunnels-2026-06-22"`

  - `"structured-outputs-2025-11-13"`

  - `"task-budgets-2026-03-13"`

  - `"thinking-display-updates-2026-08-18"`

  - `"mid-conversation-output-config-2026-07-01"`

  - `"thinking-binding-controls-2026-08-01"`

  - `"mid-conversation-system-clear-at-2026-08-21"`

  - `"compact-2026-09-04"`

  - `"inline-tools-2026-09-15"`

  - `"mcp-client-2026-09-15"`

  - `"ce-plugins-2026-09-01"`

  - `"spend-limit-reads-2026-09-26"`

  - `"telemetry-destinations-2026-08-11"`

  - `"webhooks-2026-10-07"`

  - `"admin-user-sign-out-2026-10-08"`

  - `"message-threads-2026-08-12"`

  - `"analytics-usage-cost-2026-08-24"`

  - `"experimental-claude-tag-2026-10-21"`

  - `"admin-ip-allowlist-2026-10-22"`

  - `"ce-claude-code-managed-settings-2026-10-06"`

  - `"ce-connectors-2026-09-16"`

  - `"ce-project-tags-2026-10-09"`

  - `"efs-2026-10-01"`

  - `"google-managed-data-controls-2026-09-01"`

  - `"mcp-client-2026-11-21"`

  - `"platform-efs-attestation-2026-11-05"`

  - `"resumption-2026-10-08"`

  - `"thinking-display-titles-2026-12-01"`

  - `"user-profiles-billing-2026-10-01"`

### Returns

- `BetaFederationIssuer object`

  Registered external OIDC identity provider.

  Records an external IdP the organization trusts for the RFC 7523
  jwt-bearer grant. The `issuer_url` must match the JWT `iss` claim exactly.

  - `type: "federation_issuer"`

    default: federation_issuer

  - `id: string`

    Tagged ID of the federation issuer.

  - `archived_at: string or null`

    If set, all rules referencing this issuer reject token exchange.

    format: date-time

  - `archived_by_actor_id: string or null`

    Tagged ID (`user_`/`svac_`) of the actor that archived this issuer.

  - `check_jti: boolean`

    Whether the jwt-bearer exchange enforces JTI single-use (replay protection) for tokens from this issuer. Applies only to assertions carrying a `jti` claim; tokens without one are accepted without single-use enforcement.

  - `created_at: string`

    When this issuer was created.

    format: date-time

  - `created_by_actor_id: string or null`

    Tagged ID (`user_`/`svac_`) of the actor that created this issuer.

  - `issuer_url: string`

    The `iss` claim value. Incoming JWTs must match exactly.

  - `jwks: BetaJWKSDiscovery or BetaJWKSExplicitURL or BetaJWKSInline`

    How signing keys are obtained for signature verification.

    - `BetaJWKSDiscovery object`

      JWKS via the issuer's OIDC discovery document.

      - `type: "discovery"`

      - `ca_cert_pem: optional string or null`

        Optional custom CA (PEM) for TLS verification of the JWKS fetch.

        maxLength: 8192

      - `discovery_base: optional string or null`

        Set when the discovery URL differs from `issuer_url`.

    - `BetaJWKSExplicitURL object`

      JWKS fetched from a fixed endpoint.

      - `type: "explicit_url"`

      - `url: string`

        JWKS endpoint.

        minLength: 1

      - `ca_cert_pem: optional string or null`

        Optional custom CA (PEM) for TLS verification of the JWKS fetch.

        maxLength: 8192

    - `BetaJWKSInline object`

      JWKS supplied directly; no network fetch.

      - `type: "inline"`

      - `keys: array of map[unknown]`

        Inline JWK objects.

        minItems: 1

  - `jwks_polling_disabled_at: string or null`

    If set, Anthropic's JWKS poller has paused polling for this issuer after repeated fetch failures. Re-enable by sending `jwks_polling_disabled: false` via the issuer update endpoint (POST) once the upstream JWKS endpoint is fixed. You may need a Console session for this if the issuer backs a rule with any scope other than `workspace:developer` or `workspace:inference`. See [Permissions and constraints](https://platform.claude.com/docs/en/manage-claude/wif-admin-api?sdk=http#permissions-and-constraints).

    format: date-time

  - `max_jwt_lifetime_seconds: number`

    Maximum allowed iat→exp spread for assertions from this issuer (1-176400 seconds, i.e. up to 49h). Assertions must carry both `iat` and `exp`; a missing `iat` is rejected.

  - `name: string`

    Admin-chosen slug identifier.

  - `poll_status: BetaFederationIssuerPollStatus or null`

    Live state of Anthropic's JWKS polling for this issuer. Populated on both single-issuer retrieval and list responses, including archived issuers. Typically null for inline-key issuers (no polling), or when poll status is temporarily unavailable or polling has not started yet.

    - `consecutive_failures: number`

      Consecutive fetch failures since the last success.

    - `last_fetched_at: string or null`

      When the last successful fetch completed.

      format: date-time

    - `next_poll_at: string or null`

      When the next fetch is scheduled. Null if paused.

      format: date-time

  - `updated_at: string`

    When this issuer was last updated.

    format: date-time

  - `updated_by_actor_id: string or null`

    Tagged ID (`user_`/`svac_`) of the actor that last updated this issuer.

### Errors

Any method can also return the general [HTTP errors](https://platform.claude.com/docs/en/api/errors?sdk=http).

Each code below is the value of `error.details.error_code` in the response body.

- `sandbox_egress_restricted` (HTTP status 403)

  The request came from a Claude sandbox with restricted network access, which is not allowed to make this request. Send it from outside the sandbox, or from a sandbox with unrestricted network access.

### Example

```bash
curl https://api.anthropic.com/v1/organizations/federation_issuers/$FEDERATION_ISSUER_ID/archive \
    -X POST \
    -H 'Content-Length: 0' \
    -H 'anthropic-version: 2026-10-21' \
    -H "Authorization: Bearer $ANTHROPIC_API_KEY"
```

#### Response (200)

```json
{
  "id": "fdis_01SDCCSbTxrXDpWc1phhtcfK",
  "archived_at": "2019-12-27T18:11:19.117Z",
  "archived_by_actor_id": "archived_by_actor_id",
  "check_jti": true,
  "created_at": "2024-10-30T23:58:27.427722Z",
  "created_by_actor_id": "created_by_actor_id",
  "issuer_url": "https://token.actions.githubusercontent.com",
  "jwks": {
    "type": "discovery",
    "ca_cert_pem": "ca_cert_pem",
    "discovery_base": "discovery_base"
  },
  "jwks_polling_disabled_at": "2019-12-27T18:11:19.117Z",
  "max_jwt_lifetime_seconds": 0,
  "name": "github-actions",
  "poll_status": {
    "consecutive_failures": 0,
    "last_fetched_at": "2019-12-27T18:11:19.117Z",
    "next_poll_at": "2019-12-27T18:11:19.117Z"
  },
  "type": "federation_issuer",
  "updated_at": "2024-10-30T23:58:27.427722Z",
  "updated_by_actor_id": "updated_by_actor_id"
}
```

## Domain types

### Beta Federation Issuer

- `BetaFederationIssuer object`

  Registered external OIDC identity provider.

  Records an external IdP the organization trusts for the RFC 7523
  jwt-bearer grant. The `issuer_url` must match the JWT `iss` claim exactly.

  - `type: "federation_issuer"`

    default: federation_issuer

  - `id: string`

    Tagged ID of the federation issuer.

  - `archived_at: string or null`

    If set, all rules referencing this issuer reject token exchange.

    format: date-time

  - `archived_by_actor_id: string or null`

    Tagged ID (`user_`/`svac_`) of the actor that archived this issuer.

  - `check_jti: boolean`

    Whether the jwt-bearer exchange enforces JTI single-use (replay protection) for tokens from this issuer. Applies only to assertions carrying a `jti` claim; tokens without one are accepted without single-use enforcement.

  - `created_at: string`

    When this issuer was created.

    format: date-time

  - `created_by_actor_id: string or null`

    Tagged ID (`user_`/`svac_`) of the actor that created this issuer.

  - `issuer_url: string`

    The `iss` claim value. Incoming JWTs must match exactly.

  - `jwks: BetaJWKSDiscovery or BetaJWKSExplicitURL or BetaJWKSInline`

    How signing keys are obtained for signature verification.

    - `BetaJWKSDiscovery object`

      JWKS via the issuer's OIDC discovery document.

      - `type: "discovery"`

      - `ca_cert_pem: optional string or null`

        Optional custom CA (PEM) for TLS verification of the JWKS fetch.

        maxLength: 8192

      - `discovery_base: optional string or null`

        Set when the discovery URL differs from `issuer_url`.

    - `BetaJWKSExplicitURL object`

      JWKS fetched from a fixed endpoint.

      - `type: "explicit_url"`

      - `url: string`

        JWKS endpoint.

        minLength: 1

      - `ca_cert_pem: optional string or null`

        Optional custom CA (PEM) for TLS verification of the JWKS fetch.

        maxLength: 8192

    - `BetaJWKSInline object`

      JWKS supplied directly; no network fetch.

      - `type: "inline"`

      - `keys: array of map[unknown]`

        Inline JWK objects.

        minItems: 1

  - `jwks_polling_disabled_at: string or null`

    If set, Anthropic's JWKS poller has paused polling for this issuer after repeated fetch failures. Re-enable by sending `jwks_polling_disabled: false` via the issuer update endpoint (POST) once the upstream JWKS endpoint is fixed. You may need a Console session for this if the issuer backs a rule with any scope other than `workspace:developer` or `workspace:inference`. See [Permissions and constraints](https://platform.claude.com/docs/en/manage-claude/wif-admin-api?sdk=http#permissions-and-constraints).

    format: date-time

  - `max_jwt_lifetime_seconds: number`

    Maximum allowed iat→exp spread for assertions from this issuer (1-176400 seconds, i.e. up to 49h). Assertions must carry both `iat` and `exp`; a missing `iat` is rejected.

  - `name: string`

    Admin-chosen slug identifier.

  - `poll_status: BetaFederationIssuerPollStatus or null`

    Live state of Anthropic's JWKS polling for this issuer. Populated on both single-issuer retrieval and list responses, including archived issuers. Typically null for inline-key issuers (no polling), or when poll status is temporarily unavailable or polling has not started yet.

    - `consecutive_failures: number`

      Consecutive fetch failures since the last success.

    - `last_fetched_at: string or null`

      When the last successful fetch completed.

      format: date-time

    - `next_poll_at: string or null`

      When the next fetch is scheduled. Null if paused.

      format: date-time

  - `updated_at: string`

    When this issuer was last updated.

    format: date-time

  - `updated_by_actor_id: string or null`

    Tagged ID (`user_`/`svac_`) of the actor that last updated this issuer.

### Beta Federation Issuer Poll Status

- `BetaFederationIssuerPollStatus object`

  Status of automatic JWKS polling for a federation issuer.

  Anthropic periodically fetches the issuer's signing keys in the
  background. These fields summarize the most recent fetches so the
  health of the JWKS endpoint can be monitored.

  - `consecutive_failures: number`

    Consecutive fetch failures since the last success.

  - `last_fetched_at: string or null`

    When the last successful fetch completed.

    format: date-time

  - `next_poll_at: string or null`

    When the next fetch is scheduled. Null if paused.

    format: date-time

### Beta JWKS Discovery

- `BetaJWKSDiscovery object`

  JWKS via the issuer's OIDC discovery document.

  - `type: "discovery"`

  - `ca_cert_pem: optional string or null`

    Optional custom CA (PEM) for TLS verification of the JWKS fetch.

    maxLength: 8192

  - `discovery_base: optional string or null`

    Set when the discovery URL differs from `issuer_url`.

### Beta JWKS Explicit URL

- `BetaJWKSExplicitURL object`

  JWKS fetched from a fixed endpoint.

  - `type: "explicit_url"`

  - `url: string`

    JWKS endpoint.

    minLength: 1

  - `ca_cert_pem: optional string or null`

    Optional custom CA (PEM) for TLS verification of the JWKS fetch.

    maxLength: 8192

### Beta JWKS Inline

- `BetaJWKSInline object`

  JWKS supplied directly; no network fetch.

  - `type: "inline"`

  - `keys: array of map[unknown]`

    Inline JWK objects.

    minItems: 1