---
title: Items
url: https://platform.claude.com/docs/en/api/beta/compliance/review/items
---

# Items

## Get Review Item

**GET** `/v1/compliance/review/items/{item_id}`

Get a message that Anthropic flagged for your organization to review, including its request and response. If the message was recorded with a user profile, send the profile's ID in the `anthropic-user-profile-id` header.

In a Claude Console organization, use an OAuth token with the `flagged_messages:read` scope. The token's user or service account must have the Admin role.

A Compliance Access Key needs the `read:compliance_review_items` scope. A key of a parent organization, or of an organization under one, can use `read:compliance_user_data` or `read:org_audit` instead.

A 404 means the message doesn't exist, isn't flagged or can't be read with your credential. Flagged messages may also return a 404 if they're outside your credential's organization or belong to your end customer's user profile or Workspace.

A 400 may include one of these codes in `error.details.error_code`:

- `cmek_key_disabled`, `storage_bucket_unreadable` or `customer_storage_refusal_unattributed` means access to your encryption key or storage bucket was refused.
- `api_key_not_restricted_to_organization` means your API key covers all organizations under a parent that has the Compliance API turned off. Create a new key in the organization where your current key was created, which has the Compliance API on. Choose "Only this organization" if you see that option.

### Path parameters

- `item_id: string`

  The ID of the item. For a message, its ID as the client received it or as a review case lists it, such as `msg_...`.

### Headers

- `"anthropic-version": optional string`

  The version of the Claude API you want to use.

  Read more about versioning and our version history [here](https://platform.claude.com/docs/en/api/versioning?sdk=http).

- `"anthropic-beta": optional array of AnthropicBeta`

  Optional header to specify the beta version(s) you want to use.

  - `string`

  - `"computer-use-2024-10-22"`

  - `"computer-use-2025-01-24"`

  - `"output-128k-2025-02-19"`

  - `"mcp-client-2025-04-04"`

  - `"mcp-client-2025-11-20"`

  - `"dev-full-thinking-2025-05-14"`

  - `"interleaved-thinking-2025-05-14"`

  - `"code-execution-2025-05-22"`

  - `"context-1m-2025-08-07"`

  - `"context-management-2025-06-27"`

  - `"model-context-window-exceeded-2025-08-26"`

  - `"fast-mode-2026-02-01"`

  - `"output-300k-2026-03-24"`

  - `"user-profiles-2026-03-24"`

  - `"user-profiles-2026-08-18"`

  - `"user-profiles-2026-09-04"`

  - `"advisor-tool-2026-03-01"`

  - `"managed-agents-2026-04-01"`

  - `"dreaming-2026-04-21"`

  - `"thinking-token-count-2026-05-13"`

  - `"server-side-fallback-2026-06-01"`

  - `"server-side-fallback-2026-07-01"`

  - `"fallback-credit-2026-06-01"`

  - `"fallback-credit-2026-07-01"`

  - `"agent-memory-2026-07-22"`

  - `"mid-conversation-tool-changes-2026-07-01"`

  - `"compact-2026-01-12"`

  - `"computer-use-2025-11-24"`

  - `"mcp-tunnels-2026-06-22"`

  - `"structured-outputs-2025-11-13"`

  - `"task-budgets-2026-03-13"`

  - `"thinking-display-updates-2026-08-18"`

  - `"mid-conversation-output-config-2026-07-01"`

  - `"thinking-binding-controls-2026-08-01"`

  - `"mid-conversation-system-clear-at-2026-08-21"`

  - `"compact-2026-09-04"`

  - `"inline-tools-2026-09-15"`

  - `"mcp-client-2026-09-15"`

  - `"ce-plugins-2026-09-01"`

  - `"spend-limit-reads-2026-09-26"`

  - `"telemetry-destinations-2026-08-11"`

  - `"webhooks-2026-10-07"`

  - `"admin-user-sign-out-2026-10-08"`

  - `"message-threads-2026-08-12"`

  - `"analytics-usage-cost-2026-08-24"`

  - `"experimental-claude-tag-2026-10-21"`

  - `"admin-ip-allowlist-2026-10-22"`

  - `"ce-claude-code-managed-settings-2026-10-06"`

  - `"ce-connectors-2026-09-16"`

  - `"ce-project-tags-2026-10-09"`

  - `"efs-2026-10-01"`

  - `"google-managed-data-controls-2026-09-01"`

  - `"mcp-client-2026-11-21"`

  - `"platform-efs-attestation-2026-11-05"`

  - `"resumption-2026-10-08"`

  - `"thinking-display-titles-2026-12-01"`

  - `"user-profiles-billing-2026-10-01"`

- `"anthropic-user-profile-id": optional string`

  The ID of the user profile that the message was recorded with (`uprof_...`). Send it for a message recorded with a user profile, and leave it out for a message recorded with none.

### Returns

- `BetaComplianceReviewItem object`

  One stored item that the organization it belongs to can read for review.

  - `type: "compliance_review_item"`

    The object type, always `compliance_review_item`.

  - `actor: BetaComplianceReviewActor or null`

    For a message, who it is attributed to. Null when no sender was recorded. New types can appear, so accept a type that you don't know.

    - `BetaComplianceReviewUserActor object`

      A user: the signed-in user who sent the message, the user that the sending API key is linked to, or the creator of a key in a Claude Code Workspace.

      - `type: "user_actor"`

      - `email_address: string or null`

        The user's email address. Set only for a current member of an organization that the API key can read.

      - `user_id: string`

        The ID of the user (`user_...`).

    - `BetaComplianceReviewAPIActor object`

      An API key, when the message is attributed to no user or service account.

      - `type: "api_actor"`

      - `api_key_id: string`

        The ID of the API key (`apikey_...`).

    - `BetaComplianceReviewServiceAccountActor object`

      A service account.

      - `type: "service_account_actor"`

      - `service_account_id: string`

        The ID of the service account (`svac_...`).

    - `BetaComplianceReviewFederatedActor object`

      The cloud identity that sent the message through Claude Models on Google Cloud (Anthropic managed) or Claude Platform on AWS.

      - `type: "federated_actor"`

      - `provider: BetaComplianceReviewFederatedActorProvider`

        The cloud account that the identity called from. New types can appear, so accept a type that you don't know.

        - `BetaComplianceReviewAWSProvider object`

          An AWS account.

          - `type: "aws"`

          - `account_id: string`

            The ID of the AWS account.

          - `signed_principal: string`

            The ARN of the caller's IAM principal, which AWS signed.

        - `BetaComplianceReviewGCPProvider object`

          A Google Cloud project.

          - `type: "gcp"`

          - `project_number: string`

            The number of the Google Cloud project.

      - `subject: string`

        The identity, as its cloud names it. On AWS, the ARN of the caller's session, or of its IAM principal when there is none. The last part of a role session's ARN is the session name, which the caller may have chosen. AWS signed `provider.signed_principal`.

  - `content_expires_at: string`

    Read the item, and save any copy you need, by this time. The item can stop being readable sooner.

    format: date-time

  - `created_at: string`

    For a message, when Anthropic received the call.

    format: date-time

  - `details: BetaComplianceReviewItemDetails`

    What is particular to this kind of item. New types can appear, so accept a type that you don't know.

    - `BetaComplianceReviewMessageDetails object`

      A message sent to Claude.

      - `type: "message"`

      - `content: BetaComplianceReviewMessageContent or null`

        The stored request and response. Null when `content_unavailable_reason` is set. New types can appear, so accept a type that you don't know.

        - `BetaComplianceReviewCreateMessageContent object`

          A request to create a message, and its response.

          - `type: "create_message"`

          - `request: map[unknown]`

            The `POST /v1/messages` request body, without thinking blocks or unpublished fields. For a user's message from an Anthropic app, such as Claude Code, `system` is a placeholder.

          - `response: BetaMessage or null`

            The model's `Message`, without thinking blocks or unpublished fields. Null when no response was stored, for example because the client disconnected.

            - `type: "message"`

              Object type.

              For Messages, this is always `"message"`.

              default: message

            - `id: string`

              Unique object identifier.

              The format and length of IDs may change over time.

            - `container: BetaContainer or null`

              Information about the container used in this request.

              This will be non-null if a container tool (e.g. code execution) was used.

              - `id: string`

                Identifier for the container used in this request

              - `expires_at: string`

                The time at which the container will expire.

                format: date-time

              - `skills: array of BetaContainerSkill or null`

                Skills loaded in the container

                - `type: "anthropic" or "custom"`

                  Type of skill - either 'anthropic' (built-in) or 'custom' (user-defined)

                  - `"anthropic"`

                  - `"custom"`

                - `skill_id: string`

                  Skill ID

                  minLength: 1, maxLength: 64

                - `version: string`

                  The resolved version: a skill version ID for custom skills.

                  minLength: 1, maxLength: 64

            - `content: array of BetaContentBlock`

              Content generated by the model.

              This is an array of content blocks, each of which has a `type` that determines its shape.

              Example:

              ```json
              [{"type": "text", "text": "Hi, I'm Claude."}]
              ```

              If the request input `messages` ended with an `assistant` turn, then the response `content` will continue directly from that last turn. You can use this to constrain the model's output.

              For example, if the input `messages` were:

              ```json
              [
                {"role": "user", "content": "What's the Greek name for Sun? (A) Sol (B) Helios (C) Sun"},
                {"role": "assistant", "content": "The best answer is ("}
              ]
              ```

              Then the response `content` might be:

              ```json
              [{"type": "text", "text": "B)"}]
              ```

              - `BetaTextBlock object`

                - `type: "text"`

                  default: text

                - `citations: array of BetaTextCitation or null`

                  Citations supporting the text block.

                  The type of citation returned will depend on the type of document being cited. Citing a PDF results in `page_location`, plain text results in `char_location`, and content document results in `content_block_location`.

                  - `BetaCitationCharLocation object`

                    - `type: "char_location"`

                      default: char_location

                    - `cited_text: string`

                    - `document_index: number`

                      minimum: 0

                    - `document_title: string or null`

                    - `end_char_index: number`

                    - `file_id: string or null`

                    - `start_char_index: number`

                      minimum: 0

                  - `BetaCitationPageLocation object`

                    - `type: "page_location"`

                      default: page_location

                    - `cited_text: string`

                    - `document_index: number`

                      minimum: 0

                    - `document_title: string or null`

                    - `end_page_number: number`

                    - `file_id: string or null`

                    - `start_page_number: number`

                      minimum: 1

                  - `BetaCitationContentBlockLocation object`

                    - `type: "content_block_location"`

                      default: content_block_location

                    - `cited_text: string`

                      The full text of the cited block range, concatenated.

                      Always equals the contents of `content[start_block_index:end_block_index]` joined together. The text block is the minimal citable unit; this field is never a substring of a single block. Not counted toward output tokens, and not counted toward input tokens when sent back in subsequent turns.

                    - `document_index: number`

                      minimum: 0

                    - `document_title: string or null`

                    - `end_block_index: number`

                      Exclusive 0-based end index of the cited block range in the source's `content` array.

                      Always greater than `start_block_index`; a single-block citation has `end_block_index = start_block_index + 1`.

                    - `file_id: string or null`

                    - `start_block_index: number`

                      0-based index of the first cited block in the source's `content` array.

                      minimum: 0

                  - `BetaCitationsWebSearchResultLocation object`

                    - `type: "web_search_result_location"`

                      default: web_search_result_location

                    - `cited_text: string`

                    - `encrypted_index: string`

                    - `title: string or null`

                      maxLength: 512

                    - `url: string`

                  - `BetaCitationSearchResultLocation object`

                    - `type: "search_result_location"`

                      default: search_result_location

                    - `cited_text: string`

                      The full text of the cited block range, concatenated.

                      Always equals the contents of `content[start_block_index:end_block_index]` joined together. The text block is the minimal citable unit; this field is never a substring of a single block. Not counted toward output tokens, and not counted toward input tokens when sent back in subsequent turns.

                    - `end_block_index: number`

                      Exclusive 0-based end index of the cited block range in the source's `content` array.

                      Always greater than `start_block_index`; a single-block citation has `end_block_index = start_block_index + 1`.

                    - `search_result_index: number`

                      0-based index of the cited search result among all `search_result` content blocks in the request, in the order they appear across messages and tool results.

                      Counted separately from `document_index`; server-side web search results are not included in this count.

                      minimum: 0

                    - `source: string`

                    - `start_block_index: number`

                      0-based index of the first cited block in the source's `content` array.

                      minimum: 0

                    - `title: string or null`

                - `text: string`

              - `BetaThinkingBlock object`

                - `type: "thinking"`

                  default: thinking

                - `signature: string`

                  A value used to verify that this thinking block was generated by Claude when it is passed back to the API.

                  This is an opaque field and should not be interpreted or parsed. When passing thinking blocks back to the API (required when using tools with extended thinking), pass them back exactly as received, with this field intact.

                  See [extended thinking](https://platform.claude.com/docs/en/build-with-claude/extended-thinking?sdk=http) for details.

                - `thinking: string`

                  The text of Claude's thinking process for this block.

              - `BetaRedactedThinkingBlock object`

                - `type: "redacted_thinking"`

                  default: redacted_thinking

                - `data: string`

                  The contents of this redacted thinking block, returned when portions of the model's thinking were safety-redacted. This field is opaque and encrypted, with no readable content.

                  Pass `redacted_thinking` blocks back to the API unchanged when continuing a multi-turn conversation.

                  See [extended thinking](https://platform.claude.com/docs/en/build-with-claude/extended-thinking?sdk=http#redacted-thinking-blocks) for details.

              - `BetaToolUseBlock object`

                - `type: "tool_use"`

                  default: tool_use

                - `id: string`

                  pattern: ^[a-zA-Z0-9_-]+$

                - `input: map[unknown]`

                - `name: string`

                  minLength: 1

                - `caller: optional BetaDirectCaller or BetaServerToolCaller or BetaServerToolCaller20260120`

                  - `BetaDirectCaller object`

                    Tool invocation directly from the model.

                    - `type: "direct"`

                  - `BetaServerToolCaller object`

                    Tool invocation generated by a server-side tool.

                    - `type: "code_execution_20250825"`

                    - `tool_id: string`

                      pattern: ^srvtoolu_[a-zA-Z0-9_]+$

                  - `BetaServerToolCaller20260120 object`

                    - `type: "code_execution_20260120"`

                    - `tool_id: string`

                      pattern: ^srvtoolu_[a-zA-Z0-9_]+$

                - `toolset_name: optional string or null`

                  For a toolset member tool_use, the toolset family.

                  minLength: 1, maxLength: 64, pattern: ^[a-zA-Z0-9_-]+$

              - `BetaServerToolUseBlock object`

                - `type: "server_tool_use"`

                  default: server_tool_use

                - `id: string`

                  pattern: ^srvtoolu_[a-zA-Z0-9_]+$

                - `input: map[unknown]`

                - `name: "advisor" or "web_search" or "web_fetch" or 5 more`

                  - `"advisor"`

                  - `"web_search"`

                  - `"web_fetch"`

                  - `"code_execution"`

                  - `"bash_code_execution"`

                  - `"text_editor_code_execution"`

                  - `"tool_search_tool_regex"`

                  - `"tool_search_tool_bm25"`

                - `caller: optional BetaDirectCaller or BetaServerToolCaller or BetaServerToolCaller20260120`

                  - `BetaDirectCaller object`

                    Tool invocation directly from the model.

                  - `BetaServerToolCaller object`

                    Tool invocation generated by a server-side tool.

                  - `BetaServerToolCaller20260120 object`

              - `BetaWebSearchToolResultBlock object`

                - `type: "web_search_tool_result"`

                  default: web_search_tool_result

                - `content: BetaWebSearchToolResultBlockContent`

                  - `BetaWebSearchToolResultErrorObject object`

                    - `type: "web_search_tool_result_error"`

                      default: web_search_tool_result_error

                    - `error_code: BetaWebSearchToolResultErrorCode`

                      - `"invalid_tool_input"`

                      - `"unavailable"`

                      - `"max_uses_exceeded"`

                      - `"too_many_requests"`

                      - `"query_too_long"`

                      - `"request_too_large"`

                  - `array of BetaWebSearchResultBlock`

                    - `type: "web_search_result"`

                      default: web_search_result

                    - `encrypted_content: string`

                    - `page_age: string or null`

                    - `title: string`

                    - `url: string`

                - `tool_use_id: string`

                  pattern: ^srvtoolu_[a-zA-Z0-9_]+$

                - `caller: optional BetaDirectCaller or BetaServerToolCaller or BetaServerToolCaller20260120`

                  - `BetaDirectCaller object`

                    Tool invocation directly from the model.

                  - `BetaServerToolCaller object`

                    Tool invocation generated by a server-side tool.

                  - `BetaServerToolCaller20260120 object`

              - `BetaWebFetchToolResultBlock object`

                - `type: "web_fetch_tool_result"`

                  default: web_fetch_tool_result

                - `content: BetaWebFetchToolResultErrorBlock or BetaWebFetchBlock`

                  - `BetaWebFetchToolResultErrorBlock object`

                    - `type: "web_fetch_tool_result_error"`

                      default: web_fetch_tool_result_error

                    - `error_code: BetaWebFetchToolResultErrorCode`

                      - `"invalid_tool_input"`

                      - `"url_too_long"`

                      - `"url_not_allowed"`

                      - `"url_not_in_prior_context"`

                      - `"url_not_accessible"`

                      - `"unsupported_content_type"`

                      - `"too_many_requests"`

                      - `"max_uses_exceeded"`

                      - `"unavailable"`

                      - `"content_too_large"`

                  - `BetaWebFetchBlock object`

                    - `type: "web_fetch_result"`

                      default: web_fetch_result

                    - `content: BetaDocumentBlock`

                      - `type: "document"`

                        default: document

                      - `citations: BetaCitationConfig or null`

                        Citation configuration for the document

                        - `enabled: boolean`

                          default: false

                      - `source: BetaBase64PDFSource or BetaPlainTextSource`

                        - `BetaBase64PDFSource object`

                          - `type: "base64"`

                          - `data: string`

                            format: byte

                          - `media_type: "application/pdf"`

                        - `BetaPlainTextSource object`

                          - `type: "text"`

                          - `data: string`

                          - `media_type: "text/plain"`

                      - `title: string or null`

                        The title of the document

                    - `retrieved_at: string or null`

                      ISO 8601 timestamp when the content was retrieved

                    - `url: string`

                      Fetched content URL

                - `tool_use_id: string`

                  pattern: ^srvtoolu_[a-zA-Z0-9_]+$

                - `caller: optional BetaDirectCaller or BetaServerToolCaller or BetaServerToolCaller20260120`

                  - `BetaDirectCaller object`

                    Tool invocation directly from the model.

                  - `BetaServerToolCaller object`

                    Tool invocation generated by a server-side tool.

                  - `BetaServerToolCaller20260120 object`

              - `BetaAdvisorToolResultBlock object`

                - `type: "advisor_tool_result"`

                  default: advisor_tool_result

                - `content: BetaAdvisorToolResultErrorObject or BetaAdvisorResultBlock or BetaAdvisorRedactedResultBlock`

                  - `BetaAdvisorToolResultErrorObject object`

                    - `type: "advisor_tool_result_error"`

                      default: advisor_tool_result_error

                    - `error_code: "max_uses_exceeded" or "prompt_too_long" or "too_many_requests" or 4 more`

                      - `"max_uses_exceeded"`

                      - `"prompt_too_long"`

                      - `"too_many_requests"`

                      - `"overloaded"`

                      - `"unavailable"`

                      - `"execution_time_exceeded"`

                      - `"model_not_found"`

                  - `BetaAdvisorResultBlock object`

                    - `type: "advisor_result"`

                      default: advisor_result

                    - `stop_reason: string or null`

                      The advisor sub-inference's stop reason (same values as the top-level message `stop_reason`). `max_tokens` indicates the advisor's output was truncated at the tool's `max_tokens` value or the advisor model's policy cap.

                    - `text: string`

                  - `BetaAdvisorRedactedResultBlock object`

                    - `type: "advisor_redacted_result"`

                      default: advisor_redacted_result

                    - `encrypted_content: string`

                      Opaque blob containing the advisor's output. Round-trip verbatim; do not inspect or modify.

                    - `stop_reason: string or null`

                      The advisor sub-inference's stop reason (same values as the top-level message `stop_reason`).

                - `tool_use_id: string`

                  pattern: ^srvtoolu_[a-zA-Z0-9_]+$

              - `BetaCodeExecutionToolResultBlock object`

                - `type: "code_execution_tool_result"`

                  default: code_execution_tool_result

                - `content: BetaCodeExecutionToolResultBlockContent`

                  - `BetaCodeExecutionToolResultErrorObject object`

                    - `type: "code_execution_tool_result_error"`

                      default: code_execution_tool_result_error

                    - `error_code: BetaCodeExecutionToolResultErrorCode`

                      - `"invalid_tool_input"`

                      - `"unavailable"`

                      - `"too_many_requests"`

                      - `"execution_time_exceeded"`

                  - `BetaCodeExecutionResultBlock object`

                    - `type: "code_execution_result"`

                      default: code_execution_result

                    - `content: array of BetaCodeExecutionOutputBlock`

                      - `type: "code_execution_output"`

                        default: code_execution_output

                      - `file_id: string`

                    - `return_code: number`

                    - `stderr: string`

                    - `stdout: string`

                  - `BetaEncryptedCodeExecutionResultBlock object`

                    The output and exit code of Python code that Claude ran with the code execution tool, with standard output in encrypted form.

                    The API returns this block in place of `code_execution_result` when the code called the web search tool.

                    See the [programmatic tool calling guide](https://platform.claude.com/docs/en/agents-and-tools/tool-use/programmatic-tool-calling?sdk=http) to learn more about programmatic tool calling.

                    - `type: "encrypted_code_execution_result"`

                      default: encrypted_code_execution_result

                    - `content: array of BetaCodeExecutionOutputBlock`

                      - `type: "code_execution_output"`

                        default: code_execution_output

                      - `file_id: string`

                    - `encrypted_stdout: string`

                    - `return_code: number`

                    - `stderr: string`

                - `tool_use_id: string`

                  pattern: ^srvtoolu_[a-zA-Z0-9_]+$

              - `BetaBashCodeExecutionToolResultBlock object`

                - `type: "bash_code_execution_tool_result"`

                  default: bash_code_execution_tool_result

                - `content: BetaBashCodeExecutionToolResultErrorObject or BetaBashCodeExecutionResultBlock`

                  - `BetaBashCodeExecutionToolResultErrorObject object`

                    - `type: "bash_code_execution_tool_result_error"`

                      default: bash_code_execution_tool_result_error

                    - `error_code: "invalid_tool_input" or "unavailable" or "too_many_requests" or 2 more`

                      - `"invalid_tool_input"`

                      - `"unavailable"`

                      - `"too_many_requests"`

                      - `"execution_time_exceeded"`

                      - `"output_file_too_large"`

                  - `BetaBashCodeExecutionResultBlock object`

                    - `type: "bash_code_execution_result"`

                      default: bash_code_execution_result

                    - `content: array of BetaBashCodeExecutionOutputBlock`

                      - `type: "bash_code_execution_output"`

                        default: bash_code_execution_output

                      - `file_id: string`

                    - `return_code: number`

                    - `stderr: string`

                    - `stdout: string`

                - `tool_use_id: string`

                  pattern: ^srvtoolu_[a-zA-Z0-9_]+$

              - `BetaTextEditorCodeExecutionToolResultBlock object`

                - `type: "text_editor_code_execution_tool_result"`

                  default: text_editor_code_execution_tool_result

                - `content: BetaTextEditorCodeExecutionToolResultErrorObject or BetaTextEditorCodeExecutionViewResultBlock or BetaTextEditorCodeExecutionCreateResultBlock or BetaTextEditorCodeExecutionStrReplaceResultBlock`

                  - `BetaTextEditorCodeExecutionToolResultErrorObject object`

                    - `type: "text_editor_code_execution_tool_result_error"`

                      default: text_editor_code_execution_tool_result_error

                    - `error_code: "invalid_tool_input" or "unavailable" or "too_many_requests" or 2 more`

                      - `"invalid_tool_input"`

                      - `"unavailable"`

                      - `"too_many_requests"`

                      - `"execution_time_exceeded"`

                      - `"file_not_found"`

                    - `error_message: string or null`

                  - `BetaTextEditorCodeExecutionViewResultBlock object`

                    - `type: "text_editor_code_execution_view_result"`

                      default: text_editor_code_execution_view_result

                    - `content: string`

                    - `file_type: "text" or "image" or "pdf"`

                      - `"text"`

                      - `"image"`

                      - `"pdf"`

                    - `num_lines: number or null`

                    - `start_line: number or null`

                    - `total_lines: number or null`

                  - `BetaTextEditorCodeExecutionCreateResultBlock object`

                    - `type: "text_editor_code_execution_create_result"`

                      default: text_editor_code_execution_create_result

                    - `is_file_update: boolean`

                  - `BetaTextEditorCodeExecutionStrReplaceResultBlock object`

                    - `type: "text_editor_code_execution_str_replace_result"`

                      default: text_editor_code_execution_str_replace_result

                    - `lines: array of string or null`

                    - `new_lines: number or null`

                    - `new_start: number or null`

                    - `old_lines: number or null`

                    - `old_start: number or null`

                - `tool_use_id: string`

                  pattern: ^srvtoolu_[a-zA-Z0-9_]+$

              - `BetaToolSearchToolResultBlock object`

                - `type: "tool_search_tool_result"`

                  default: tool_search_tool_result

                - `content: BetaToolSearchToolResultErrorObject or BetaToolSearchToolSearchResultBlock`

                  - `BetaToolSearchToolResultErrorObject object`

                    - `type: "tool_search_tool_result_error"`

                      default: tool_search_tool_result_error

                    - `error_code: "invalid_tool_input" or "unavailable" or "too_many_requests" or "execution_time_exceeded"`

                      - `"invalid_tool_input"`

                      - `"unavailable"`

                      - `"too_many_requests"`

                      - `"execution_time_exceeded"`

                    - `error_message: string or null`

                  - `BetaToolSearchToolSearchResultBlock object`

                    - `type: "tool_search_tool_search_result"`

                      default: tool_search_tool_search_result

                    - `tool_references: array of BetaToolReferenceBlock`

                      - `type: "tool_reference"`

                        default: tool_reference

                      - `tool_name: string`

                        minLength: 1, maxLength: 256, pattern: ^[a-zA-Z0-9_-]{1,256}$

                - `tool_use_id: string`

                  pattern: ^srvtoolu_[a-zA-Z0-9_]+$

              - `BetaMCPToolUseBlock object`

                - `type: "mcp_tool_use"`

                  default: mcp_tool_use

                - `id: string`

                  pattern: ^[a-zA-Z0-9_-]+$

                - `input: map[unknown]`

                - `name: string`

                  The name of the MCP tool

                - `server_name: string`

                  The name of the MCP server

              - `BetaMCPToolResultBlock object`

                - `type: "mcp_tool_result"`

                  default: mcp_tool_result

                - `content: string or array of BetaMCPToolResultContent`

                  - `string`

                  - `BetaMCPToolResultBlockContent = array of BetaMCPToolResultContent`

                    - `BetaTextBlock object`

                    - `BetaMCPToolResultImageBlock object`

                      An image that an MCP tool returned. A `text` block takes the place of an image that is left out.

                      - `type: "image"`

                        default: image

                      - `source: BetaBase64ImageSource`

                        The image's media type and base64 data.

                        - `BetaBase64ImageSource object`

                          - `type: "base64"`

                          - `data: string`

                            format: byte

                          - `media_type: "image/jpeg" or "image/png" or "image/gif" or "image/webp"`

                            - `"image/jpeg"`

                            - `"image/png"`

                            - `"image/gif"`

                            - `"image/webp"`

                - `is_error: boolean`

                  default: false

                - `tool_use_id: string`

                  pattern: ^[a-zA-Z0-9_-]+$

              - `BetaContainerUploadBlock object`

                Response model for a file uploaded to the container.

                - `type: "container_upload"`

                  default: container_upload

                - `file_id: string`

              - `BetaCompactionBlock object`

                A summary that stands in for the messages it summarizes.

                A block that carries a `signature` (the compact-2026-09-04 beta) never has
                null content. A block without a `signature` has null content when no
                summary was produced. A block with null content can be sent back as
                returned, and the server ignores it.

                - `type: "compaction"`

                  default: compaction

                - `content: string or null`

                  The summary text, or null when no summary was produced. Never null on a block that carries a `signature`.

                - `encrypted_content: string or null`

                  Opaque metadata from prior compaction, to be round-tripped verbatim

                - `signature: optional string or null`

                  Signature over the summary, to be sent back with the block verbatim

                - `tool_changes: optional array of BetaResponseToolAdditionBlock or BetaResponseToolRemovalBlock or null`

                  Under compact-2026-09-04, the `tool_addition` and `tool_removal` blocks that take the request's `tools` to the tool set in effect when the summarized messages end. Absent, never `[]`, when those messages held no tool block or the server did not record the changes. The request's `tools` then apply after the summary, and a caller that still needs the changes sends them itself in a `role: "system"` message after the block. Send the block back unchanged. `null` and `[]` sent back mean absent.

                  - `BetaResponseToolAdditionBlock object`

                    An entry of a `compaction` block's `tool_changes`: a tool the
                    compacted range made available, as a reference to a `tools` entry or
                    MCP toolset, or as the tool definition in effect at the end of the
                    range, by value. Send it back unchanged.

                    - `type: "tool_addition"`

                      default: tool_addition

                    - `tool: BetaResponseToolChangeToolReference or BetaResponseToolChangeMCPToolReference or BetaResponseToolChangeMCPToolsetReference or BetaToolChangeToolDefinition`

                      The tool made available: a reference to a `tools` entry or MCP toolset, or a `tool_definition` carrying the definition by value.

                      - `BetaResponseToolChangeToolReference object`

                        Reference to a single tool, by the name the model uses to call it, as
                        a `compaction` block's `tool_changes` entry reports it: a tool
                        declared in `tools` or defined by an earlier `tool_addition` block.
                        Send it back unchanged with the block.

                        - `type: "tool_reference"`

                          default: tool_reference

                        - `name: string`

                      - `BetaResponseToolChangeMCPToolReference object`

                        Reference to a single MCP tool, by its server and its name on that
                        server, as a `compaction` block's `tool_changes` entry reports it.
                        Send it back unchanged with the block.

                        - `type: "mcp_tool_reference"`

                          default: mcp_tool_reference

                        - `name: string`

                        - `server_name: string`

                      - `BetaResponseToolChangeMCPToolsetReference object`

                        Reference to every tool in the named MCP server's toolset, as a
                        `compaction` block's `tool_changes` entry reports it. Send it back
                        unchanged with the block.

                        - `type: "mcp_toolset_reference"`

                          default: mcp_toolset_reference

                        - `server_name: string`

                      - `BetaToolChangeToolDefinition object`

                        A tool defined by value, as a `compaction` block's `tool_changes` entry
                        reports it: `definition` is the tool's definition as it was sent, in the
                        form of a `tools` entry, without `cache_control`. Send it back unchanged
                        with the block.

                        - `type: "tool_definition"`

                          default: tool_definition

                        - `definition: BetaResponseToolUnion`

                          - `BetaResponseTool object`

                            A custom tool definition, as sent.

                            - `type: optional "custom" or null`

                            - `input_schema: BetaResponseToolInputSchema`

                              [JSON schema](https://json-schema.org/draft/2020-12) for this tool's input.

                              This defines the shape of the `input` that your tool accepts and that the model will produce.

                              - `type: "object"`

                              - `properties: optional map[unknown] or null`

                              - `required: optional array of string or null`

                            - `name: string`

                              Name of the tool.

                              This is how the tool will be called by the model and in `tool_use` blocks.

                              minLength: 1, maxLength: 128, pattern: ^[a-zA-Z0-9_-]{1,128}$

                            - `allowed_callers: optional array of "direct" or "code_execution_20250825" or "code_execution_20260120" or "code_execution_20260521"`

                              - `"direct"`

                              - `"code_execution_20250825"`

                              - `"code_execution_20260120"`

                              - `"code_execution_20260521"`

                            - `defer_loading: optional boolean`

                              If true, tool will not be included in initial system prompt. Only loaded when returned via tool_reference from tool search.

                            - `description: optional string`

                              Description of what this tool does.

                              Tool descriptions should be as detailed as possible. The more information that the model has about what the tool is and how to use it, the better it will perform. You can use natural language descriptions to reinforce important aspects of the tool input JSON schema.

                            - `eager_input_streaming: optional boolean or null`

                              Enable eager input streaming for this tool. When true, tool input parameters will be streamed incrementally as they are generated, and types will be inferred on-the-fly rather than buffering the full JSON output. When false, streaming is disabled for this tool even if the fine-grained-tool-streaming beta is active. When null (default), uses the default behavior based on beta headers.

                            - `input_examples: optional array of map[unknown]`

                            - `strict: optional boolean`

                              When true, guarantees schema validation on tool names and inputs

                          - `BetaToolBash20241022 object`

                            - `type: "bash_20241022"`

                            - `name: "bash"`

                              Name of the tool.

                              This is how the tool will be called by the model and in `tool_use` blocks.

                            - `allowed_callers: optional array of "direct" or "code_execution_20250825" or "code_execution_20260120" or "code_execution_20260521"`

                              - `"direct"`

                              - `"code_execution_20250825"`

                              - `"code_execution_20260120"`

                              - `"code_execution_20260521"`

                            - `cache_control: optional BetaCacheControlEphemeral or null`

                              Create a cache control breakpoint at this content block.

                              - `type: "ephemeral"`

                              - `ttl: optional "5m" or "1h"`

                                The time-to-live for the cache control breakpoint.

                                This may be one the following values:

                                - `5m`: 5 minutes
                                - `1h`: 1 hour

                                Defaults to `5m`. See [prompt caching pricing](https://platform.claude.com/docs/en/build-with-claude/prompt-caching?sdk=http) for details.

                                - `"5m"`

                                - `"1h"`

                            - `defer_loading: optional boolean`

                              If true, tool will not be included in initial system prompt. Only loaded when returned via tool_reference from tool search.

                            - `input_examples: optional array of map[unknown]`

                            - `strict: optional boolean`

                              When true, guarantees schema validation on tool names and inputs

                          - `BetaToolBash20250124 object`

                            - `type: "bash_20250124"`

                            - `name: "bash"`

                              Name of the tool.

                              This is how the tool will be called by the model and in `tool_use` blocks.

                            - `allowed_callers: optional array of "direct" or "code_execution_20250825" or "code_execution_20260120" or "code_execution_20260521"`

                              - `"direct"`

                              - `"code_execution_20250825"`

                              - `"code_execution_20260120"`

                              - `"code_execution_20260521"`

                            - `cache_control: optional BetaCacheControlEphemeral or null`

                              Create a cache control breakpoint at this content block.

                            - `defer_loading: optional boolean`

                              If true, tool will not be included in initial system prompt. Only loaded when returned via tool_reference from tool search.

                            - `input_examples: optional array of map[unknown]`

                            - `strict: optional boolean`

                              When true, guarantees schema validation on tool names and inputs

                          - `BetaCodeExecutionTool20250522 object`

                            - `type: "code_execution_20250522"`

                            - `name: "code_execution"`

                              Name of the tool.

                              This is how the tool will be called by the model and in `tool_use` blocks.

                            - `allowed_callers: optional array of "direct" or "code_execution_20250825" or "code_execution_20260120" or "code_execution_20260521"`

                              - `"direct"`

                              - `"code_execution_20250825"`

                              - `"code_execution_20260120"`

                              - `"code_execution_20260521"`

                            - `cache_control: optional BetaCacheControlEphemeral or null`

                              Create a cache control breakpoint at this content block.

                            - `defer_loading: optional boolean`

                              If true, tool will not be included in initial system prompt. Only loaded when returned via tool_reference from tool search.

                            - `strict: optional boolean`

                              When true, guarantees schema validation on tool names and inputs

                          - `BetaCodeExecutionTool20250825 object`

                            - `type: "code_execution_20250825"`

                            - `name: "code_execution"`

                              Name of the tool.

                              This is how the tool will be called by the model and in `tool_use` blocks.

                            - `allowed_callers: optional array of "direct" or "code_execution_20250825" or "code_execution_20260120" or "code_execution_20260521"`

                              - `"direct"`

                              - `"code_execution_20250825"`

                              - `"code_execution_20260120"`

                              - `"code_execution_20260521"`

                            - `cache_control: optional BetaCacheControlEphemeral or null`

                              Create a cache control breakpoint at this content block.

                            - `defer_loading: optional boolean`

                              If true, tool will not be included in initial system prompt. Only loaded when returned via tool_reference from tool search.

                            - `strict: optional boolean`

                              When true, guarantees schema validation on tool names and inputs

                          - `BetaCodeExecutionTool20260120 object`

                            A `tools` entry for the code execution tool, version `code_execution_20260120`. It adds REPL state persistence to version `code_execution_20250825`.

                            REPL state persistence applies with programmatic tool calling. With it, the Python interpreter state, such as variable bindings, persists across requests that reuse the container.

                            See the [code execution tool guide](https://platform.claude.com/docs/en/agents-and-tools/tool-use/code-execution-tool?sdk=http#tool-versions) to learn what each tool version adds.

                            - `type: "code_execution_20260120"`

                            - `name: "code_execution"`

                              Name of the tool.

                              This is how the tool will be called by the model and in `tool_use` blocks.

                            - `allowed_callers: optional array of "direct" or "code_execution_20250825" or "code_execution_20260120" or "code_execution_20260521"`

                              - `"direct"`

                              - `"code_execution_20250825"`

                              - `"code_execution_20260120"`

                              - `"code_execution_20260521"`

                            - `cache_control: optional BetaCacheControlEphemeral or null`

                              Create a cache control breakpoint at this content block.

                            - `defer_loading: optional boolean`

                              If true, tool will not be included in initial system prompt. Only loaded when returned via tool_reference from tool search.

                            - `strict: optional boolean`

                              When true, guarantees schema validation on tool names and inputs

                          - `BetaCodeExecutionTool20260521 object`

                            Code execution tool with REPL state persistence.

                            - `type: "code_execution_20260521"`

                            - `name: "code_execution"`

                              Name of the tool.

                              This is how the tool will be called by the model and in `tool_use` blocks.

                            - `allowed_callers: optional array of "direct" or "code_execution_20250825" or "code_execution_20260120" or "code_execution_20260521"`

                              - `"direct"`

                              - `"code_execution_20250825"`

                              - `"code_execution_20260120"`

                              - `"code_execution_20260521"`

                            - `cache_control: optional BetaCacheControlEphemeral or null`

                              Create a cache control breakpoint at this content block.

                            - `defer_loading: optional boolean`

                              If true, tool will not be included in initial system prompt. Only loaded when returned via tool_reference from tool search.

                            - `strict: optional boolean`

                              When true, guarantees schema validation on tool names and inputs

                          - `BetaBrowserToolset20260801 object`

                            The browser toolset: a single `tools[]` entry (carrying no
                            `name`) that declares the browser tool family. The model is served
                            the family's tool with any members disabled via `configs` removed
                            from its schema.

                            - `type: "browser_toolset_20260801"`

                            - `cache_control: optional BetaCacheControlEphemeral or null`

                              Create a cache control breakpoint at this content block.

                            - `configs: optional BetaBrowserToolsetConfigs or null`

                              Sparse per-member overrides, keyed by member name. Absent, null, and {} are equivalent; a member's defaults apply wherever its key is absent.

                              - `type: optional BetaBrowserTypeConfig or null`

                                `type`'s config overrides.

                                - `defer_loading: optional boolean or null`

                                  Defer loading for this member. Must resolve to the same value on every enabled member of the toolset.

                                - `enabled: optional boolean or null`

                                  Whether this member is offered to the model. Default is per member, per the toolset's documentation. A member whose enabled resolves false is withheld from the served schema.

                              - `close_tab: optional BetaBrowserCloseTabConfig or null`

                                `close_tab`'s config overrides.

                                - `defer_loading: optional boolean or null`

                                  Defer loading for this member. Must resolve to the same value on every enabled member of the toolset.

                                - `enabled: optional boolean or null`

                                  Whether this member is offered to the model. Default is per member, per the toolset's documentation. A member whose enabled resolves false is withheld from the served schema.

                              - `double_click: optional BetaBrowserDoubleClickConfig or null`

                                `double_click`'s config overrides.

                                - `defer_loading: optional boolean or null`

                                  Defer loading for this member. Must resolve to the same value on every enabled member of the toolset.

                                - `enabled: optional boolean or null`

                                  Whether this member is offered to the model. Default is per member, per the toolset's documentation. A member whose enabled resolves false is withheld from the served schema.

                              - `file_upload: optional BetaBrowserFileUploadConfig or null`

                                `file_upload`'s config overrides.

                                - `defer_loading: optional boolean or null`

                                  Defer loading for this member. Must resolve to the same value on every enabled member of the toolset.

                                - `enabled: optional boolean or null`

                                  Whether this member is offered to the model. Default is per member, per the toolset's documentation. A member whose enabled resolves false is withheld from the served schema.

                              - `find: optional BetaBrowserFindConfig or null`

                                `find`'s config overrides.

                                - `defer_loading: optional boolean or null`

                                  Defer loading for this member. Must resolve to the same value on every enabled member of the toolset.

                                - `enabled: optional boolean or null`

                                  Whether this member is offered to the model. Default is per member, per the toolset's documentation. A member whose enabled resolves false is withheld from the served schema.

                              - `form_input: optional BetaBrowserFormInputConfig or null`

                                `form_input`'s config overrides.

                                - `defer_loading: optional boolean or null`

                                  Defer loading for this member. Must resolve to the same value on every enabled member of the toolset.

                                - `enabled: optional boolean or null`

                                  Whether this member is offered to the model. Default is per member, per the toolset's documentation. A member whose enabled resolves false is withheld from the served schema.

                              - `get_page_text: optional BetaBrowserGetPageTextConfig or null`

                                `get_page_text`'s config overrides.

                                - `defer_loading: optional boolean or null`

                                  Defer loading for this member. Must resolve to the same value on every enabled member of the toolset.

                                - `enabled: optional boolean or null`

                                  Whether this member is offered to the model. Default is per member, per the toolset's documentation. A member whose enabled resolves false is withheld from the served schema.

                              - `hold_key: optional BetaBrowserHoldKeyConfig or null`

                                `hold_key`'s config overrides.

                                - `defer_loading: optional boolean or null`

                                  Defer loading for this member. Must resolve to the same value on every enabled member of the toolset.

                                - `enabled: optional boolean or null`

                                  Whether this member is offered to the model. Default is per member, per the toolset's documentation. A member whose enabled resolves false is withheld from the served schema.

                              - `hover: optional BetaBrowserHoverConfig or null`

                                `hover`'s config overrides.

                                - `defer_loading: optional boolean or null`

                                  Defer loading for this member. Must resolve to the same value on every enabled member of the toolset.

                                - `enabled: optional boolean or null`

                                  Whether this member is offered to the model. Default is per member, per the toolset's documentation. A member whose enabled resolves false is withheld from the served schema.

                              - `javascript_exec: optional BetaBrowserJavaScriptExecConfig or null`

                                `javascript_exec`'s config overrides.

                                - `defer_loading: optional boolean or null`

                                  Defer loading for this member. Must resolve to the same value on every enabled member of the toolset.

                                - `enabled: optional boolean or null`

                                  Whether this member is offered to the model. Default is per member, per the toolset's documentation. A member whose enabled resolves false is withheld from the served schema.

                              - `key: optional BetaBrowserKeyConfig or null`

                                `key`'s config overrides.

                                - `defer_loading: optional boolean or null`

                                  Defer loading for this member. Must resolve to the same value on every enabled member of the toolset.

                                - `enabled: optional boolean or null`

                                  Whether this member is offered to the model. Default is per member, per the toolset's documentation. A member whose enabled resolves false is withheld from the served schema.

                              - `left_click: optional BetaBrowserLeftClickConfig or null`

                                `left_click`'s config overrides.

                                - `defer_loading: optional boolean or null`

                                  Defer loading for this member. Must resolve to the same value on every enabled member of the toolset.

                                - `enabled: optional boolean or null`

                                  Whether this member is offered to the model. Default is per member, per the toolset's documentation. A member whose enabled resolves false is withheld from the served schema.

                              - `left_click_drag: optional BetaBrowserLeftClickDragConfig or null`

                                `left_click_drag`'s config overrides.

                                - `defer_loading: optional boolean or null`

                                  Defer loading for this member. Must resolve to the same value on every enabled member of the toolset.

                                - `enabled: optional boolean or null`

                                  Whether this member is offered to the model. Default is per member, per the toolset's documentation. A member whose enabled resolves false is withheld from the served schema.

                              - `left_mouse_down: optional BetaBrowserLeftMouseDownConfig or null`

                                `left_mouse_down`'s config overrides.

                                - `defer_loading: optional boolean or null`

                                  Defer loading for this member. Must resolve to the same value on every enabled member of the toolset.

                                - `enabled: optional boolean or null`

                                  Whether this member is offered to the model. Default is per member, per the toolset's documentation. A member whose enabled resolves false is withheld from the served schema.

                              - `left_mouse_up: optional BetaBrowserLeftMouseUpConfig or null`

                                `left_mouse_up`'s config overrides.

                                - `defer_loading: optional boolean or null`

                                  Defer loading for this member. Must resolve to the same value on every enabled member of the toolset.

                                - `enabled: optional boolean or null`

                                  Whether this member is offered to the model. Default is per member, per the toolset's documentation. A member whose enabled resolves false is withheld from the served schema.

                              - `list_tabs: optional BetaBrowserListTabsConfig or null`

                                `list_tabs`'s config overrides.

                                - `defer_loading: optional boolean or null`

                                  Defer loading for this member. Must resolve to the same value on every enabled member of the toolset.

                                - `enabled: optional boolean or null`

                                  Whether this member is offered to the model. Default is per member, per the toolset's documentation. A member whose enabled resolves false is withheld from the served schema.

                              - `middle_click: optional BetaBrowserMiddleClickConfig or null`

                                `middle_click`'s config overrides.

                                - `defer_loading: optional boolean or null`

                                  Defer loading for this member. Must resolve to the same value on every enabled member of the toolset.

                                - `enabled: optional boolean or null`

                                  Whether this member is offered to the model. Default is per member, per the toolset's documentation. A member whose enabled resolves false is withheld from the served schema.

                              - `mouse_move: optional BetaBrowserMouseMoveConfig or null`

                                `mouse_move`'s config overrides.

                                - `defer_loading: optional boolean or null`

                                  Defer loading for this member. Must resolve to the same value on every enabled member of the toolset.

                                - `enabled: optional boolean or null`

                                  Whether this member is offered to the model. Default is per member, per the toolset's documentation. A member whose enabled resolves false is withheld from the served schema.

                              - `navigate: optional BetaBrowserNavigateConfig or null`

                                `navigate`'s config overrides.

                                - `defer_loading: optional boolean or null`

                                  Defer loading for this member. Must resolve to the same value on every enabled member of the toolset.

                                - `enabled: optional boolean or null`

                                  Whether this member is offered to the model. Default is per member, per the toolset's documentation. A member whose enabled resolves false is withheld from the served schema.

                              - `new_tab: optional BetaBrowserNewTabConfig or null`

                                `new_tab`'s config overrides.

                                - `defer_loading: optional boolean or null`

                                  Defer loading for this member. Must resolve to the same value on every enabled member of the toolset.

                                - `enabled: optional boolean or null`

                                  Whether this member is offered to the model. Default is per member, per the toolset's documentation. A member whose enabled resolves false is withheld from the served schema.

                              - `read_console: optional BetaBrowserReadConsoleConfig or null`

                                `read_console`'s config overrides.

                                - `defer_loading: optional boolean or null`

                                  Defer loading for this member. Must resolve to the same value on every enabled member of the toolset.

                                - `enabled: optional boolean or null`

                                  Whether this member is offered to the model. Default is per member, per the toolset's documentation. A member whose enabled resolves false is withheld from the served schema.

                              - `read_network: optional BetaBrowserReadNetworkConfig or null`

                                `read_network`'s config overrides.

                                - `defer_loading: optional boolean or null`

                                  Defer loading for this member. Must resolve to the same value on every enabled member of the toolset.

                                - `enabled: optional boolean or null`

                                  Whether this member is offered to the model. Default is per member, per the toolset's documentation. A member whose enabled resolves false is withheld from the served schema.

                              - `read_page: optional BetaBrowserReadPageConfig or null`

                                `read_page`'s config overrides.

                                - `defer_loading: optional boolean or null`

                                  Defer loading for this member. Must resolve to the same value on every enabled member of the toolset.

                                - `enabled: optional boolean or null`

                                  Whether this member is offered to the model. Default is per member, per the toolset's documentation. A member whose enabled resolves false is withheld from the served schema.

                              - `right_click: optional BetaBrowserRightClickConfig or null`

                                `right_click`'s config overrides.

                                - `defer_loading: optional boolean or null`

                                  Defer loading for this member. Must resolve to the same value on every enabled member of the toolset.

                                - `enabled: optional boolean or null`

                                  Whether this member is offered to the model. Default is per member, per the toolset's documentation. A member whose enabled resolves false is withheld from the served schema.

                              - `screenshot: optional BetaBrowserScreenshotConfig or null`

                                `screenshot`'s config overrides.

                                - `defer_loading: optional boolean or null`

                                  Defer loading for this member. Must resolve to the same value on every enabled member of the toolset.

                                - `enabled: optional boolean or null`

                                  Whether this member is offered to the model. Default is per member, per the toolset's documentation. A member whose enabled resolves false is withheld from the served schema.

                              - `scroll: optional BetaBrowserScrollConfig or null`

                                `scroll`'s config overrides.

                                - `defer_loading: optional boolean or null`

                                  Defer loading for this member. Must resolve to the same value on every enabled member of the toolset.

                                - `enabled: optional boolean or null`

                                  Whether this member is offered to the model. Default is per member, per the toolset's documentation. A member whose enabled resolves false is withheld from the served schema.

                              - `scroll_to: optional BetaBrowserScrollToConfig or null`

                                `scroll_to`'s config overrides.

                                - `defer_loading: optional boolean or null`

                                  Defer loading for this member. Must resolve to the same value on every enabled member of the toolset.

                                - `enabled: optional boolean or null`

                                  Whether this member is offered to the model. Default is per member, per the toolset's documentation. A member whose enabled resolves false is withheld from the served schema.

                              - `switch_tab: optional BetaBrowserSwitchTabConfig or null`

                                `switch_tab`'s config overrides.

                                - `defer_loading: optional boolean or null`

                                  Defer loading for this member. Must resolve to the same value on every enabled member of the toolset.

                                - `enabled: optional boolean or null`

                                  Whether this member is offered to the model. Default is per member, per the toolset's documentation. A member whose enabled resolves false is withheld from the served schema.

                              - `triple_click: optional BetaBrowserTripleClickConfig or null`

                                `triple_click`'s config overrides.

                                - `defer_loading: optional boolean or null`

                                  Defer loading for this member. Must resolve to the same value on every enabled member of the toolset.

                                - `enabled: optional boolean or null`

                                  Whether this member is offered to the model. Default is per member, per the toolset's documentation. A member whose enabled resolves false is withheld from the served schema.

                              - `wait: optional BetaBrowserWaitConfig or null`

                                `wait`'s config overrides.

                                - `defer_loading: optional boolean or null`

                                  Defer loading for this member. Must resolve to the same value on every enabled member of the toolset.

                                - `enabled: optional boolean or null`

                                  Whether this member is offered to the model. Default is per member, per the toolset's documentation. A member whose enabled resolves false is withheld from the served schema.

                              - `zoom: optional BetaBrowserZoomConfig or null`

                                `zoom`'s config overrides.

                                - `defer_loading: optional boolean or null`

                                  Defer loading for this member. Must resolve to the same value on every enabled member of the toolset.

                                - `enabled: optional boolean or null`

                                  Whether this member is offered to the model. Default is per member, per the toolset's documentation. A member whose enabled resolves false is withheld from the served schema.

                          - `BetaToolComputerUse20241022 object`

                            - `type: "computer_20241022"`

                            - `display_height_px: number`

                              The height of the display in pixels.

                              minimum: 1

                            - `display_width_px: number`

                              The width of the display in pixels.

                              minimum: 1

                            - `name: "computer"`

                              Name of the tool.

                              This is how the tool will be called by the model and in `tool_use` blocks.

                            - `allowed_callers: optional array of "direct" or "code_execution_20250825" or "code_execution_20260120" or "code_execution_20260521"`

                              - `"direct"`

                              - `"code_execution_20250825"`

                              - `"code_execution_20260120"`

                              - `"code_execution_20260521"`

                            - `cache_control: optional BetaCacheControlEphemeral or null`

                              Create a cache control breakpoint at this content block.

                            - `defer_loading: optional boolean`

                              If true, tool will not be included in initial system prompt. Only loaded when returned via tool_reference from tool search.

                            - `display_number: optional number or null`

                              The X11 display number (e.g. 0, 1) for the display.

                              minimum: 0

                            - `input_examples: optional array of map[unknown]`

                            - `strict: optional boolean`

                              When true, guarantees schema validation on tool names and inputs

                          - `BetaMemoryTool20250818 object`

                            - `type: "memory_20250818"`

                            - `name: "memory"`

                              Name of the tool.

                              This is how the tool will be called by the model and in `tool_use` blocks.

                            - `allowed_callers: optional array of "direct" or "code_execution_20250825" or "code_execution_20260120" or "code_execution_20260521"`

                              - `"direct"`

                              - `"code_execution_20250825"`

                              - `"code_execution_20260120"`

                              - `"code_execution_20260521"`

                            - `cache_control: optional BetaCacheControlEphemeral or null`

                              Create a cache control breakpoint at this content block.

                            - `defer_loading: optional boolean`

                              If true, tool will not be included in initial system prompt. Only loaded when returned via tool_reference from tool search.

                            - `input_examples: optional array of map[unknown]`

                            - `strict: optional boolean`

                              When true, guarantees schema validation on tool names and inputs

                          - `BetaToolComputerUse20250124 object`

                            - `type: "computer_20250124"`

                            - `display_height_px: number`

                              The height of the display in pixels.

                              minimum: 1

                            - `display_width_px: number`

                              The width of the display in pixels.

                              minimum: 1

                            - `name: "computer"`

                              Name of the tool.

                              This is how the tool will be called by the model and in `tool_use` blocks.

                            - `allowed_callers: optional array of "direct" or "code_execution_20250825" or "code_execution_20260120" or "code_execution_20260521"`

                              - `"direct"`

                              - `"code_execution_20250825"`

                              - `"code_execution_20260120"`

                              - `"code_execution_20260521"`

                            - `cache_control: optional BetaCacheControlEphemeral or null`

                              Create a cache control breakpoint at this content block.

                            - `defer_loading: optional boolean`

                              If true, tool will not be included in initial system prompt. Only loaded when returned via tool_reference from tool search.

                            - `display_number: optional number or null`

                              The X11 display number (e.g. 0, 1) for the display.

                              minimum: 0

                            - `input_examples: optional array of map[unknown]`

                            - `strict: optional boolean`

                              When true, guarantees schema validation on tool names and inputs

                          - `BetaToolTextEditor20241022 object`

                            - `type: "text_editor_20241022"`

                            - `name: "str_replace_editor"`

                              Name of the tool.

                              This is how the tool will be called by the model and in `tool_use` blocks.

                            - `allowed_callers: optional array of "direct" or "code_execution_20250825" or "code_execution_20260120" or "code_execution_20260521"`

                              - `"direct"`

                              - `"code_execution_20250825"`

                              - `"code_execution_20260120"`

                              - `"code_execution_20260521"`

                            - `cache_control: optional BetaCacheControlEphemeral or null`

                              Create a cache control breakpoint at this content block.

                            - `defer_loading: optional boolean`

                              If true, tool will not be included in initial system prompt. Only loaded when returned via tool_reference from tool search.

                            - `input_examples: optional array of map[unknown]`

                            - `strict: optional boolean`

                              When true, guarantees schema validation on tool names and inputs

                          - `BetaToolComputerUse20251124 object`

                            - `type: "computer_20251124"`

                            - `display_height_px: number`

                              The height of the display in pixels.

                              minimum: 1

                            - `display_width_px: number`

                              The width of the display in pixels.

                              minimum: 1

                            - `name: "computer"`

                              Name of the tool.

                              This is how the tool will be called by the model and in `tool_use` blocks.

                            - `allowed_callers: optional array of "direct" or "code_execution_20250825" or "code_execution_20260120" or "code_execution_20260521"`

                              - `"direct"`

                              - `"code_execution_20250825"`

                              - `"code_execution_20260120"`

                              - `"code_execution_20260521"`

                            - `cache_control: optional BetaCacheControlEphemeral or null`

                              Create a cache control breakpoint at this content block.

                            - `defer_loading: optional boolean`

                              If true, tool will not be included in initial system prompt. Only loaded when returned via tool_reference from tool search.

                            - `display_number: optional number or null`

                              The X11 display number (e.g. 0, 1) for the display.

                              minimum: 0

                            - `enable_zoom: optional boolean`

                              Whether to enable an action to take a zoomed-in screenshot of the screen.

                            - `input_examples: optional array of map[unknown]`

                            - `strict: optional boolean`

                              When true, guarantees schema validation on tool names and inputs

                          - `BetaComputerToolset20260801 object`

                            The computer toolset: a single `tools[]` entry (carrying no
                            `name`) that declares the computer tool family. The model is
                            served the family's tool with any members disabled via `configs`
                            removed from its schema. Every member is enabled by default, zoom
                            included. The single-tool options `display_number` and
                            `enable_zoom` are not fields of a toolset entry — it carries only
                            `type`, `configs`, and `cache_control`; zoom is controlled
                            via `configs.zoom.enabled`.

                            - `type: "computer_toolset_20260801"`

                            - `cache_control: optional BetaCacheControlEphemeral or null`

                              Create a cache control breakpoint at this content block.

                            - `configs: optional BetaComputerToolsetConfigs or null`

                              Sparse per-member overrides, keyed by member name. Absent, null, and {} are equivalent; a member's defaults apply wherever its key is absent.

                              - `type: optional BetaComputerTypeConfig or null`

                                `type`'s config overrides.

                                - `defer_loading: optional boolean or null`

                                  Defer loading for this member. Must resolve to the same value on every enabled member of the toolset.

                                - `enabled: optional boolean or null`

                                  Whether this member is offered to the model. Default is per member, per the toolset's documentation. A member whose enabled resolves false is withheld from the served schema.

                              - `cursor_position: optional BetaComputerCursorPositionConfig or null`

                                `cursor_position`'s config overrides.

                                - `defer_loading: optional boolean or null`

                                  Defer loading for this member. Must resolve to the same value on every enabled member of the toolset.

                                - `enabled: optional boolean or null`

                                  Whether this member is offered to the model. Default is per member, per the toolset's documentation. A member whose enabled resolves false is withheld from the served schema.

                              - `double_click: optional BetaComputerDoubleClickConfig or null`

                                `double_click`'s config overrides.

                                - `defer_loading: optional boolean or null`

                                  Defer loading for this member. Must resolve to the same value on every enabled member of the toolset.

                                - `enabled: optional boolean or null`

                                  Whether this member is offered to the model. Default is per member, per the toolset's documentation. A member whose enabled resolves false is withheld from the served schema.

                              - `hold_key: optional BetaComputerHoldKeyConfig or null`

                                `hold_key`'s config overrides.

                                - `defer_loading: optional boolean or null`

                                  Defer loading for this member. Must resolve to the same value on every enabled member of the toolset.

                                - `enabled: optional boolean or null`

                                  Whether this member is offered to the model. Default is per member, per the toolset's documentation. A member whose enabled resolves false is withheld from the served schema.

                              - `key: optional BetaComputerKeyConfig or null`

                                `key`'s config overrides.

                                - `defer_loading: optional boolean or null`

                                  Defer loading for this member. Must resolve to the same value on every enabled member of the toolset.

                                - `enabled: optional boolean or null`

                                  Whether this member is offered to the model. Default is per member, per the toolset's documentation. A member whose enabled resolves false is withheld from the served schema.

                              - `left_click: optional BetaComputerLeftClickConfig or null`

                                `left_click`'s config overrides.

                                - `defer_loading: optional boolean or null`

                                  Defer loading for this member. Must resolve to the same value on every enabled member of the toolset.

                                - `enabled: optional boolean or null`

                                  Whether this member is offered to the model. Default is per member, per the toolset's documentation. A member whose enabled resolves false is withheld from the served schema.

                              - `left_click_drag: optional BetaComputerLeftClickDragConfig or null`

                                `left_click_drag`'s config overrides.

                                - `defer_loading: optional boolean or null`

                                  Defer loading for this member. Must resolve to the same value on every enabled member of the toolset.

                                - `enabled: optional boolean or null`

                                  Whether this member is offered to the model. Default is per member, per the toolset's documentation. A member whose enabled resolves false is withheld from the served schema.

                              - `left_mouse_down: optional BetaComputerLeftMouseDownConfig or null`

                                `left_mouse_down`'s config overrides.

                                - `defer_loading: optional boolean or null`

                                  Defer loading for this member. Must resolve to the same value on every enabled member of the toolset.

                                - `enabled: optional boolean or null`

                                  Whether this member is offered to the model. Default is per member, per the toolset's documentation. A member whose enabled resolves false is withheld from the served schema.

                              - `left_mouse_up: optional BetaComputerLeftMouseUpConfig or null`

                                `left_mouse_up`'s config overrides.

                                - `defer_loading: optional boolean or null`

                                  Defer loading for this member. Must resolve to the same value on every enabled member of the toolset.

                                - `enabled: optional boolean or null`

                                  Whether this member is offered to the model. Default is per member, per the toolset's documentation. A member whose enabled resolves false is withheld from the served schema.

                              - `middle_click: optional BetaComputerMiddleClickConfig or null`

                                `middle_click`'s config overrides.

                                - `defer_loading: optional boolean or null`

                                  Defer loading for this member. Must resolve to the same value on every enabled member of the toolset.

                                - `enabled: optional boolean or null`

                                  Whether this member is offered to the model. Default is per member, per the toolset's documentation. A member whose enabled resolves false is withheld from the served schema.

                              - `mouse_move: optional BetaComputerMouseMoveConfig or null`

                                `mouse_move`'s config overrides.

                                - `defer_loading: optional boolean or null`

                                  Defer loading for this member. Must resolve to the same value on every enabled member of the toolset.

                                - `enabled: optional boolean or null`

                                  Whether this member is offered to the model. Default is per member, per the toolset's documentation. A member whose enabled resolves false is withheld from the served schema.

                              - `right_click: optional BetaComputerRightClickConfig or null`

                                `right_click`'s config overrides.

                                - `defer_loading: optional boolean or null`

                                  Defer loading for this member. Must resolve to the same value on every enabled member of the toolset.

                                - `enabled: optional boolean or null`

                                  Whether this member is offered to the model. Default is per member, per the toolset's documentation. A member whose enabled resolves false is withheld from the served schema.

                              - `screenshot: optional BetaComputerScreenshotConfig or null`

                                `screenshot`'s config overrides.

                                - `defer_loading: optional boolean or null`

                                  Defer loading for this member. Must resolve to the same value on every enabled member of the toolset.

                                - `enabled: optional boolean or null`

                                  Whether this member is offered to the model. Default is per member, per the toolset's documentation. A member whose enabled resolves false is withheld from the served schema.

                              - `scroll: optional BetaComputerScrollConfig or null`

                                `scroll`'s config overrides.

                                - `defer_loading: optional boolean or null`

                                  Defer loading for this member. Must resolve to the same value on every enabled member of the toolset.

                                - `enabled: optional boolean or null`

                                  Whether this member is offered to the model. Default is per member, per the toolset's documentation. A member whose enabled resolves false is withheld from the served schema.

                              - `triple_click: optional BetaComputerTripleClickConfig or null`

                                `triple_click`'s config overrides.

                                - `defer_loading: optional boolean or null`

                                  Defer loading for this member. Must resolve to the same value on every enabled member of the toolset.

                                - `enabled: optional boolean or null`

                                  Whether this member is offered to the model. Default is per member, per the toolset's documentation. A member whose enabled resolves false is withheld from the served schema.

                              - `wait: optional BetaComputerWaitConfig or null`

                                `wait`'s config overrides.

                                - `defer_loading: optional boolean or null`

                                  Defer loading for this member. Must resolve to the same value on every enabled member of the toolset.

                                - `enabled: optional boolean or null`

                                  Whether this member is offered to the model. Default is per member, per the toolset's documentation. A member whose enabled resolves false is withheld from the served schema.

                              - `zoom: optional BetaComputerZoomConfig or null`

                                `zoom`'s config overrides.

                                - `defer_loading: optional boolean or null`

                                  Defer loading for this member. Must resolve to the same value on every enabled member of the toolset.

                                - `enabled: optional boolean or null`

                                  Whether this member is offered to the model. Default is per member, per the toolset's documentation. A member whose enabled resolves false is withheld from the served schema.

                          - `BetaToolTextEditor20250124 object`

                            - `type: "text_editor_20250124"`

                            - `name: "str_replace_editor"`

                              Name of the tool.

                              This is how the tool will be called by the model and in `tool_use` blocks.

                            - `allowed_callers: optional array of "direct" or "code_execution_20250825" or "code_execution_20260120" or "code_execution_20260521"`

                              - `"direct"`

                              - `"code_execution_20250825"`

                              - `"code_execution_20260120"`

                              - `"code_execution_20260521"`

                            - `cache_control: optional BetaCacheControlEphemeral or null`

                              Create a cache control breakpoint at this content block.

                            - `defer_loading: optional boolean`

                              If true, tool will not be included in initial system prompt. Only loaded when returned via tool_reference from tool search.

                            - `input_examples: optional array of map[unknown]`

                            - `strict: optional boolean`

                              When true, guarantees schema validation on tool names and inputs

                          - `BetaToolTextEditor20250429 object`

                            - `type: "text_editor_20250429"`

                            - `name: "str_replace_based_edit_tool"`

                              Name of the tool.

                              This is how the tool will be called by the model and in `tool_use` blocks.

                            - `allowed_callers: optional array of "direct" or "code_execution_20250825" or "code_execution_20260120" or "code_execution_20260521"`

                              - `"direct"`

                              - `"code_execution_20250825"`

                              - `"code_execution_20260120"`

                              - `"code_execution_20260521"`

                            - `cache_control: optional BetaCacheControlEphemeral or null`

                              Create a cache control breakpoint at this content block.

                            - `defer_loading: optional boolean`

                              If true, tool will not be included in initial system prompt. Only loaded when returned via tool_reference from tool search.

                            - `input_examples: optional array of map[unknown]`

                            - `strict: optional boolean`

                              When true, guarantees schema validation on tool names and inputs

                          - `BetaToolTextEditor20250728 object`

                            - `type: "text_editor_20250728"`

                            - `name: "str_replace_based_edit_tool"`

                              Name of the tool.

                              This is how the tool will be called by the model and in `tool_use` blocks.

                            - `allowed_callers: optional array of "direct" or "code_execution_20250825" or "code_execution_20260120" or "code_execution_20260521"`

                              - `"direct"`

                              - `"code_execution_20250825"`

                              - `"code_execution_20260120"`

                              - `"code_execution_20260521"`

                            - `cache_control: optional BetaCacheControlEphemeral or null`

                              Create a cache control breakpoint at this content block.

                            - `defer_loading: optional boolean`

                              If true, tool will not be included in initial system prompt. Only loaded when returned via tool_reference from tool search.

                            - `input_examples: optional array of map[unknown]`

                            - `max_characters: optional number or null`

                              Maximum number of characters to display when viewing a file. If not specified, defaults to displaying the full file.

                              minimum: 1

                            - `strict: optional boolean`

                              When true, guarantees schema validation on tool names and inputs

                          - `BetaWebSearchTool20250305 object`

                            - `type: "web_search_20250305"`

                            - `name: "web_search"`

                              Name of the tool.

                              This is how the tool will be called by the model and in `tool_use` blocks.

                            - `allowed_callers: optional array of "direct" or "code_execution_20250825" or "code_execution_20260120" or "code_execution_20260521"`

                              - `"direct"`

                              - `"code_execution_20250825"`

                              - `"code_execution_20260120"`

                              - `"code_execution_20260521"`

                            - `allowed_domains: optional array of string or null`

                              If provided, only these domains will be included in results. Cannot be used alongside `blocked_domains`.

                            - `blocked_domains: optional array of string or null`

                              If provided, these domains will never appear in results. Cannot be used alongside `allowed_domains`.

                            - `cache_control: optional BetaCacheControlEphemeral or null`

                              Create a cache control breakpoint at this content block.

                            - `defer_loading: optional boolean`

                              If true, tool will not be included in initial system prompt. Only loaded when returned via tool_reference from tool search.

                            - `max_uses: optional number or null`

                              Maximum number of times the tool can be used in the API request.

                              minimum: 1

                            - `strict: optional boolean`

                              When true, guarantees schema validation on tool names and inputs

                            - `user_location: optional BetaUserLocation or null`

                              Parameters for the user's location. Used to provide more relevant search results.

                              - `type: "approximate"`

                              - `city: optional string or null`

                                The city of the user.

                                minLength: 1, maxLength: 255

                              - `country: optional string or null`

                                The two letter [ISO country code](https://en.wikipedia.org/wiki/ISO_3166-1_alpha-2) of the user.

                                minLength: 2, maxLength: 2

                              - `region: optional string or null`

                                The region of the user.

                                minLength: 1, maxLength: 255

                              - `timezone: optional string or null`

                                The [IANA timezone](https://nodatime.org/TimeZones) of the user.

                                minLength: 1, maxLength: 255

                          - `BetaWebFetchTool20250910 object`

                            - `type: "web_fetch_20250910"`

                            - `name: "web_fetch"`

                              Name of the tool.

                              This is how the tool will be called by the model and in `tool_use` blocks.

                            - `allowed_callers: optional array of "direct" or "code_execution_20250825" or "code_execution_20260120" or "code_execution_20260521"`

                              - `"direct"`

                              - `"code_execution_20250825"`

                              - `"code_execution_20260120"`

                              - `"code_execution_20260521"`

                            - `allowed_domains: optional array of string or null`

                              List of domains to allow fetching from

                            - `blocked_domains: optional array of string or null`

                              List of domains to block fetching from

                            - `cache_control: optional BetaCacheControlEphemeral or null`

                              Create a cache control breakpoint at this content block.

                            - `citations: optional BetaCitationsConfigParam or null`

                              Citations configuration for fetched documents. Citations are disabled by default.

                              - `enabled: optional boolean`

                            - `defer_loading: optional boolean`

                              If true, tool will not be included in initial system prompt. Only loaded when returned via tool_reference from tool search.

                            - `max_content_tokens: optional number or null`

                              Maximum number of tokens used by including web page text content in the context. The limit is approximate and does not apply to binary content such as PDFs.

                              minimum: 1

                            - `max_uses: optional number or null`

                              Maximum number of times the tool can be used in the API request.

                              minimum: 1

                            - `strict: optional boolean`

                              When true, guarantees schema validation on tool names and inputs

                            - `url_sources: optional BetaWebFetchURLSources or null`

                              Which sources contribute to the set of URLs the tool may fetch. Omitted means every source.

                              - `client_tool_results: optional BetaWebFetchURLSourceAll or BetaWebFetchURLSourceNone or BetaWebFetchURLSourceOnly or BetaWebFetchURLSourceExcept`

                                Which client tools' results contribute fetchable URLs: "all", "none", or an only or except list of client tool names from tools[].

                                - `BetaWebFetchURLSourceAll object`

                                  The `url_sources` variant under which a source contributes in
                                  full: every result of the tool filter's source, or all user input.

                                  - `type: "all"`

                                - `BetaWebFetchURLSourceNone object`

                                  The `url_sources` variant under which a source contributes nothing:
                                  no result of the tool filter's source, or no user input.

                                  - `type: "none"`

                                - `BetaWebFetchURLSourceOnly object`

                                  The tool filter variant under which only the named tools' results
                                  contribute.

                                  - `type: "only"`

                                  - `tools: array of BetaWebFetchURLSourceToolReference`

                                    - `type: "tool_reference"`

                                    - `name: string`

                                - `BetaWebFetchURLSourceExcept object`

                                  The tool filter variant under which every result but the named
                                  tools' contributes.

                                  - `type: "except"`

                                  - `tools: array of BetaWebFetchURLSourceToolReference`

                                    - `type: "tool_reference"`

                                    - `name: string`

                              - `server_tool_results: optional BetaWebFetchURLSourceAll or BetaWebFetchURLSourceNone or BetaWebFetchURLSourceOnly or BetaWebFetchURLSourceExcept`

                                Which server tools' results contribute fetchable URLs: "all", "none", or an only or except list of server tool names from tools[]; only web_search and web_fetch results ever contribute.

                                - `BetaWebFetchURLSourceAll object`

                                  The `url_sources` variant under which a source contributes in
                                  full: every result of the tool filter's source, or all user input.

                                - `BetaWebFetchURLSourceNone object`

                                  The `url_sources` variant under which a source contributes nothing:
                                  no result of the tool filter's source, or no user input.

                                - `BetaWebFetchURLSourceOnly object`

                                  The tool filter variant under which only the named tools' results
                                  contribute.

                                - `BetaWebFetchURLSourceExcept object`

                                  The tool filter variant under which every result but the named
                                  tools' contributes.

                              - `user_input: optional BetaWebFetchURLSourceAll or BetaWebFetchURLSourceNone`

                                Whether URLs in user messages are fetchable: "all" or "none".

                                - `BetaWebFetchURLSourceAll object`

                                  The `url_sources` variant under which a source contributes in
                                  full: every result of the tool filter's source, or all user input.

                                - `BetaWebFetchURLSourceNone object`

                                  The `url_sources` variant under which a source contributes nothing:
                                  no result of the tool filter's source, or no user input.

                          - `BetaWebSearchTool20260209 object`

                            - `type: "web_search_20260209"`

                            - `name: "web_search"`

                              Name of the tool.

                              This is how the tool will be called by the model and in `tool_use` blocks.

                            - `allowed_callers: optional array of "direct" or "code_execution_20250825" or "code_execution_20260120" or "code_execution_20260521"`

                              - `"direct"`

                              - `"code_execution_20250825"`

                              - `"code_execution_20260120"`

                              - `"code_execution_20260521"`

                            - `allowed_domains: optional array of string or null`

                              If provided, only these domains will be included in results. Cannot be used alongside `blocked_domains`.

                            - `blocked_domains: optional array of string or null`

                              If provided, these domains will never appear in results. Cannot be used alongside `allowed_domains`.

                            - `cache_control: optional BetaCacheControlEphemeral or null`

                              Create a cache control breakpoint at this content block.

                            - `defer_loading: optional boolean`

                              If true, tool will not be included in initial system prompt. Only loaded when returned via tool_reference from tool search.

                            - `max_uses: optional number or null`

                              Maximum number of times the tool can be used in the API request.

                              minimum: 1

                            - `strict: optional boolean`

                              When true, guarantees schema validation on tool names and inputs

                            - `user_location: optional BetaUserLocation or null`

                              Parameters for the user's location. Used to provide more relevant search results.

                          - `BetaWebFetchTool20260209 object`

                            - `type: "web_fetch_20260209"`

                            - `name: "web_fetch"`

                              Name of the tool.

                              This is how the tool will be called by the model and in `tool_use` blocks.

                            - `allowed_callers: optional array of "direct" or "code_execution_20250825" or "code_execution_20260120" or "code_execution_20260521"`

                              - `"direct"`

                              - `"code_execution_20250825"`

                              - `"code_execution_20260120"`

                              - `"code_execution_20260521"`

                            - `allowed_domains: optional array of string or null`

                              List of domains to allow fetching from

                            - `blocked_domains: optional array of string or null`

                              List of domains to block fetching from

                            - `cache_control: optional BetaCacheControlEphemeral or null`

                              Create a cache control breakpoint at this content block.

                            - `citations: optional BetaCitationsConfigParam or null`

                              Citations configuration for fetched documents. Citations are disabled by default.

                            - `defer_loading: optional boolean`

                              If true, tool will not be included in initial system prompt. Only loaded when returned via tool_reference from tool search.

                            - `max_content_tokens: optional number or null`

                              Maximum number of tokens used by including web page text content in the context. The limit is approximate and does not apply to binary content such as PDFs.

                              minimum: 1

                            - `max_uses: optional number or null`

                              Maximum number of times the tool can be used in the API request.

                              minimum: 1

                            - `strict: optional boolean`

                              When true, guarantees schema validation on tool names and inputs

                            - `url_sources: optional BetaWebFetchURLSources or null`

                              Which sources contribute to the set of URLs the tool may fetch. Omitted means every source.

                          - `BetaWebFetchTool20260309 object`

                            Web fetch tool with use_cache parameter for bypassing cached content.

                            - `type: "web_fetch_20260309"`

                            - `name: "web_fetch"`

                              Name of the tool.

                              This is how the tool will be called by the model and in `tool_use` blocks.

                            - `allowed_callers: optional array of "direct" or "code_execution_20250825" or "code_execution_20260120" or "code_execution_20260521"`

                              - `"direct"`

                              - `"code_execution_20250825"`

                              - `"code_execution_20260120"`

                              - `"code_execution_20260521"`

                            - `allowed_domains: optional array of string or null`

                              List of domains to allow fetching from

                            - `blocked_domains: optional array of string or null`

                              List of domains to block fetching from

                            - `cache_control: optional BetaCacheControlEphemeral or null`

                              Create a cache control breakpoint at this content block.

                            - `citations: optional BetaCitationsConfigParam or null`

                              Citations configuration for fetched documents. Citations are disabled by default.

                            - `defer_loading: optional boolean`

                              If true, tool will not be included in initial system prompt. Only loaded when returned via tool_reference from tool search.

                            - `max_content_tokens: optional number or null`

                              Maximum number of tokens used by including web page text content in the context. The limit is approximate and does not apply to binary content such as PDFs.

                              minimum: 1

                            - `max_uses: optional number or null`

                              Maximum number of times the tool can be used in the API request.

                              minimum: 1

                            - `strict: optional boolean`

                              When true, guarantees schema validation on tool names and inputs

                            - `url_sources: optional BetaWebFetchURLSources or null`

                              Which sources contribute to the set of URLs the tool may fetch. Omitted means every source.

                            - `use_cache: optional boolean`

                              Whether to use cached content. Set to false to bypass the cache and fetch fresh content. Only set to false when the user explicitly requests fresh content or when fetching rapidly-changing sources.

                          - `BetaWebSearchTool20260318 object`

                            - `type: "web_search_20260318"`

                            - `name: "web_search"`

                              Name of the tool.

                              This is how the tool will be called by the model and in `tool_use` blocks.

                            - `allowed_callers: optional array of "direct" or "code_execution_20250825" or "code_execution_20260120" or "code_execution_20260521"`

                              - `"direct"`

                              - `"code_execution_20250825"`

                              - `"code_execution_20260120"`

                              - `"code_execution_20260521"`

                            - `allowed_domains: optional array of string or null`

                              If provided, only these domains will be included in results. Cannot be used alongside `blocked_domains`.

                            - `blocked_domains: optional array of string or null`

                              If provided, these domains will never appear in results. Cannot be used alongside `allowed_domains`.

                            - `cache_control: optional BetaCacheControlEphemeral or null`

                              Create a cache control breakpoint at this content block.

                            - `defer_loading: optional boolean`

                              If true, tool will not be included in initial system prompt. Only loaded when returned via tool_reference from tool search.

                            - `max_uses: optional number or null`

                              Maximum number of times the tool can be used in the API request.

                              minimum: 1

                            - `response_inclusion: optional "full" or "excluded"`

                              How this tool's result blocks appear in the API response when the result was consumed by a completed code_execution call in the same turn. 'full' returns the complete content (default). 'excluded' drops the nested server_tool_use and result block pair entirely. Results from direct calls, or from code_execution calls that paused before completing, are always returned in full so they can be sent back on the next turn.

                              - `"full"`

                              - `"excluded"`

                            - `strict: optional boolean`

                              When true, guarantees schema validation on tool names and inputs

                            - `user_location: optional BetaUserLocation or null`

                              Parameters for the user's location. Used to provide more relevant search results.

                          - `BetaWebFetchTool20260318 object`

                            - `type: "web_fetch_20260318"`

                            - `name: "web_fetch"`

                              Name of the tool.

                              This is how the tool will be called by the model and in `tool_use` blocks.

                            - `allowed_callers: optional array of "direct" or "code_execution_20250825" or "code_execution_20260120" or "code_execution_20260521"`

                              - `"direct"`

                              - `"code_execution_20250825"`

                              - `"code_execution_20260120"`

                              - `"code_execution_20260521"`

                            - `allowed_domains: optional array of string or null`

                              List of domains to allow fetching from

                            - `blocked_domains: optional array of string or null`

                              List of domains to block fetching from

                            - `cache_control: optional BetaCacheControlEphemeral or null`

                              Create a cache control breakpoint at this content block.

                            - `citations: optional BetaCitationsConfigParam or null`

                              Citations configuration for fetched documents. Citations are disabled by default.

                            - `defer_loading: optional boolean`

                              If true, tool will not be included in initial system prompt. Only loaded when returned via tool_reference from tool search.

                            - `max_content_tokens: optional number or null`

                              Maximum number of tokens used by including web page text content in the context. The limit is approximate and does not apply to binary content such as PDFs.

                              minimum: 1

                            - `max_uses: optional number or null`

                              Maximum number of times the tool can be used in the API request.

                              minimum: 1

                            - `response_inclusion: optional "full" or "excluded"`

                              How this tool's result blocks appear in the API response when the result was consumed by a completed code_execution call in the same turn. 'full' returns the complete content (default). 'excluded' drops the nested server_tool_use and result block pair entirely. Results from direct calls, or from code_execution calls that paused before completing, are always returned in full so they can be sent back on the next turn.

                              - `"full"`

                              - `"excluded"`

                            - `strict: optional boolean`

                              When true, guarantees schema validation on tool names and inputs

                            - `url_sources: optional BetaWebFetchURLSources or null`

                              Which sources contribute to the set of URLs the tool may fetch. Omitted means every source.

                            - `use_cache: optional boolean`

                              Whether to use cached content. Set to false to bypass the cache and fetch fresh content. Only set to false when the user explicitly requests fresh content or when fetching rapidly-changing sources.

                          - `BetaAdvisorTool20260301 object`

                            - `type: "advisor_20260301"`

                            - `model: Model`

                              The model that will complete your prompt.

                              See [models](https://docs.anthropic.com/en/docs/models-overview) for additional details and options.

                              - `"claude-opus-5-6"`

                                Powerful intelligence for coding, knowledge work, and long-running agents

                              - `"claude-sonnet-5-6"`

                                Efficient model for coding and agents

                              - `"claude-fable-5-2"`

                                Built for the most ambitious work in coding, enterprise workflows, and the sciences

                              - `"claude-mythos-5-2"`

                                Built for the most demanding cybersecurity and life sciences research, available through verification programs

                              - `"claude-haiku-5-5"`

                                Fastest model for high-volume, real-time tasks

                              - `"claude-sonnet-5-5"`

                                Efficient model for coding and agents

                              - `"claude-fable-5-1"`

                                Frontier intelligence for ambitious tasks across coding, scientific discovery, and enterprise workflows

                              - `"claude-opus-5-5"`

                                Powerful intelligence for coding, knowledge work, and long-running agents

                              - `"claude-mythos-5-1"`

                                Our most capable model for cybersecurity and biology research, available through trusted access programs

                              - `"claude-sonnet-5"`

                                Efficient model for coding and agents

                              - `"claude-fable-5"`

                                Next generation of intelligence for the hardest knowledge work and coding problems

                              - `"claude-mythos-5"`

                                Most capable model for cybersecurity and biology research

                              - `"claude-opus-5"`

                                Powerful intelligence for long-running agents and coding

                              - `"claude-opus-4-8"`

                                Powerful intelligence for long-running agents and coding

                              - `"claude-opus-4-7"`

                                Powerful intelligence for long-running agents and coding

                              - `"claude-opus-4-6"`

                                Powerful intelligence for long-running agents and coding

                              - `"claude-sonnet-4-6"`

                                Best combination of speed and intelligence

                              - `"claude-haiku-4-5"`

                              - `"claude-haiku-4-5-20251001"`

                              - `"claude-opus-4-5"`

                                **Deprecated**: Will reach end-of-life on January 22, 2027. Please migrate to claude-opus-5-5. Visit https://docs.anthropic.com/en/docs/resources/model-deprecations for more information.

                                Powerful intelligence for long-running agents and coding

                              - `"claude-opus-4-5-20251101"`

                                **Deprecated**: Will reach end-of-life on January 22, 2027. Please migrate to claude-opus-5-5. Visit https://docs.anthropic.com/en/docs/resources/model-deprecations for more information.

                                Powerful intelligence for long-running agents and coding

                              - `string`

                            - `name: "advisor"`

                              Name of the tool.

                              This is how the tool will be called by the model and in `tool_use` blocks.

                            - `allowed_callers: optional array of "direct" or "code_execution_20250825" or "code_execution_20260120" or "code_execution_20260521"`

                              - `"direct"`

                              - `"code_execution_20250825"`

                              - `"code_execution_20260120"`

                              - `"code_execution_20260521"`

                            - `cache_control: optional BetaCacheControlEphemeral or null`

                              Create a cache control breakpoint at this content block.

                            - `caching: optional BetaCacheControlEphemeral or null`

                              Caching for the advisor's own prompt. When set, each advisor call writes a cache entry at the given TTL so subsequent calls in the same conversation read the stable prefix. When omitted, the advisor prompt is not cached.

                            - `defer_loading: optional boolean`

                              If true, tool will not be included in initial system prompt. Only loaded when returned via tool_reference from tool search.

                            - `max_tokens: optional number or null`

                              Bounds the advisor's total output (thinking + text) per call. When the advisor hits this cap, the returned advisor_result or advisor_redacted_result block carries stop_reason='max_tokens', and a truncation note is appended to the advice text the worker model sees (inside the encrypted blob in redacted mode). When set, the API also passes the advisor its remaining-token budget, so the advisor shapes its output toward the cap. When omitted, the advisor model's default output cap applies and the API doesn't pass a budget.

                              minimum: 1024

                            - `max_uses: optional number or null`

                              Maximum number of times the tool can be used in the API request.

                              minimum: 1

                            - `strict: optional boolean`

                              When true, guarantees schema validation on tool names and inputs

                          - `BetaToolSearchToolBM25_20251119 object`

                            - `type: "tool_search_tool_bm25_20251119" or "tool_search_tool_bm25"`

                              - `"tool_search_tool_bm25_20251119"`

                              - `"tool_search_tool_bm25"`

                            - `name: "tool_search_tool_bm25"`

                              Name of the tool.

                              This is how the tool will be called by the model and in `tool_use` blocks.

                            - `allowed_callers: optional array of "direct" or "code_execution_20250825" or "code_execution_20260120" or "code_execution_20260521"`

                              - `"direct"`

                              - `"code_execution_20250825"`

                              - `"code_execution_20260120"`

                              - `"code_execution_20260521"`

                            - `cache_control: optional BetaCacheControlEphemeral or null`

                              Create a cache control breakpoint at this content block.

                            - `defer_loading: optional boolean`

                              If true, tool will not be included in initial system prompt. Only loaded when returned via tool_reference from tool search.

                            - `strict: optional boolean`

                              When true, guarantees schema validation on tool names and inputs

                          - `BetaToolSearchToolRegex20251119 object`

                            - `type: "tool_search_tool_regex_20251119" or "tool_search_tool_regex"`

                              - `"tool_search_tool_regex_20251119"`

                              - `"tool_search_tool_regex"`

                            - `name: "tool_search_tool_regex"`

                              Name of the tool.

                              This is how the tool will be called by the model and in `tool_use` blocks.

                            - `allowed_callers: optional array of "direct" or "code_execution_20250825" or "code_execution_20260120" or "code_execution_20260521"`

                              - `"direct"`

                              - `"code_execution_20250825"`

                              - `"code_execution_20260120"`

                              - `"code_execution_20260521"`

                            - `cache_control: optional BetaCacheControlEphemeral or null`

                              Create a cache control breakpoint at this content block.

                            - `defer_loading: optional boolean`

                              If true, tool will not be included in initial system prompt. Only loaded when returned via tool_reference from tool search.

                            - `strict: optional boolean`

                              When true, guarantees schema validation on tool names and inputs

                          - `BetaMCPToolset object`

                            Configuration for a group of tools from an MCP server.

                            Allows configuring enabled status and defer_loading for all tools
                            from an MCP server, with optional per-tool overrides.

                            - `type: "mcp_toolset"`

                            - `mcp_server_name: string`

                              Name of the MCP server to configure tools for

                              minLength: 1, maxLength: 255

                            - `cache_control: optional BetaCacheControlEphemeral or null`

                              Create a cache control breakpoint at this content block.

                            - `configs: optional map[BetaMCPToolConfig] or null`

                              Configuration overrides for specific tools, keyed by tool name

                              - `defer_loading: optional boolean`

                              - `enabled: optional boolean`

                            - `default_config: optional BetaMCPToolDefaultConfig`

                              Default configuration applied to all tools from this server

                              - `defer_loading: optional boolean`

                              - `enabled: optional boolean`

                            - `tools: optional array of BetaMCPToolParam or null`

                              The server's tool listing, pinned: when present, the server is not asked for its tools before sampling and exactly these entries, with `default_config` and `configs` applied, are the toolset's tools. Copy it from the `mcp_tool_listing` block of an earlier response.

                              - `input_schema: map[unknown]`

                                The tool's input schema as the MCP server lists it, verbatim.

                              - `name: string`

                                The tool's name as the MCP server lists it (not prefixed with the server name).

                                minLength: 1

                              - `description: optional string or null`

                                The tool's description as the MCP server lists it.

                          - `BetaWaitTool20261101 object`

                            The tool that the model calls when it has nothing to do until a running
                            tool call has a result.

                            Declare it from the first request of a conversation, so that `tools` does not
                            change midway. A request must declare it once `messages` holds a `tool_result`
                            whose `status` is `running`, or a later result for the same call.

                            The API does not wait. After a `wait` call, send your next request when a
                            result is ready, or when any `timeout_seconds` in the `wait` call's input or
                            your `max_wait_seconds` has passed. In that request, answer the `wait` call
                            with a `tool_result` of its own, and send each ready result as a `tool_result`
                            with the `tool_use_id` of the call that it belongs to.

                            - `type: "wait_20261101"`

                            - `name: "wait"`

                              Name of the tool.

                              This is how the tool will be called by the model and in `tool_use` blocks.

                            - `cache_control: optional BetaCacheControlEphemeral or null`

                              Create a cache control breakpoint at this content block.

                            - `max_wait_seconds: optional number`

                              The longest that one wait may last, in seconds. The model is told this limit. The API does not enforce it, so your code must end the wait.

                              minimum: 1, maximum: 86400

                  - `BetaResponseToolRemovalBlock object`

                    An entry of a `compaction` block's `tool_changes`: a tool of the
                    request's `tools` (or an MCP tool or toolset) that the compacted range
                    withdrew. Send it back unchanged.

                    - `type: "tool_removal"`

                      default: tool_removal

                    - `tool: BetaResponseToolChangeToolReference or BetaResponseToolChangeMCPToolReference or BetaResponseToolChangeMCPToolsetReference`

                      A reference to the withdrawn `tools` entry, MCP tool or MCP toolset.

                      - `BetaResponseToolChangeToolReference object`

                        Reference to a single tool, by the name the model uses to call it, as
                        a `compaction` block's `tool_changes` entry reports it: a tool
                        declared in `tools` or defined by an earlier `tool_addition` block.
                        Send it back unchanged with the block.

                      - `BetaResponseToolChangeMCPToolReference object`

                        Reference to a single MCP tool, by its server and its name on that
                        server, as a `compaction` block's `tool_changes` entry reports it.
                        Send it back unchanged with the block.

                      - `BetaResponseToolChangeMCPToolsetReference object`

                        Reference to every tool in the named MCP server's toolset, as a
                        `compaction` block's `tool_changes` entry reports it. Send it back
                        unchanged with the block.

              - `BetaFallbackBlock object`

                Marks the point in `content` where one model's output gives way to the next.

                One block appears per hop where a preceding model actually ran this turn and
                declined. A turn where no preceding model ran and declined has no such
                boundary and carries no block — the signal for whether a fallback model
                served the response is the presence of a `fallback_message` entry in
                `usage.iterations`, not this block.

                The block is treated like a server-tool content block for streaming: it
                arrives via the standard `content_block_start` / `content_block_stop`
                pair and carries no deltas.

                - `type: "fallback"`

                  default: fallback

                - `from: BetaFallbackInfo`

                  The model whose output ends at this point — the model that declined at this hop. When the declining hop is the requested model, its `model` echoes the top-level `model` string the caller sent (alias or canonical); when the declining hop is a fallback model, its `model` is that model's canonical id.

                  - `model: Model`

                    The model that will complete your prompt.

                    See [models](https://docs.anthropic.com/en/docs/models-overview) for additional details and options.

                - `to: BetaFallbackInfo`

                  The fallback model producing the content that follows this block. Its `model` is always the canonical id.

                - `trigger: BetaFallbackRefusalTrigger`

                  What caused the `from` model to hand over at this hop.

                  - `type: "refusal"`

                    default: refusal

                  - `category: "cyber" or "bio" or "frontier_llm" or 3 more or null`

                    The policy category that triggered the `from` model's refusal at this hop. `null` when the refusal doesn't map to a named category. Same vocabulary as `stop_details.category`.

                    - `"cyber"`

                      The request could enable cyber harm, such as malware or exploit development. Benign cybersecurity work can also trigger this category.

                    - `"bio"`

                      The request could enable biological harm, such as dangerous lab methods. Beneficial life sciences work can also trigger this category.

                    - `"frontier_llm"`

                      The request may involve work that could speed up frontier AI development. Adjacent AI research work can also trigger this category.

                    - `"reasoning_extraction"`

                      The request asks the model to reproduce its internal reasoning in the response text. To get reasoning in a structured form instead, use [adaptive thinking](https://platform.claude.com/docs/en/build-with-claude/adaptive-thinking?sdk=http).

                    - `"general_harms"`

                      The request could be related to an area that was determined as harmful. Benign work might sometimes trigger this category.

                    - `"cryptanalysis"`

                      The request could help with research aimed at breaking widely used cryptography deployed in real-world systems, including legacy or deprecated schemes, or at solving the math problems that this cryptography relies on. Benign math and cybersecurity work can also trigger this category.

              - `BetaMCPToolListingBlock object`

                The tool listing the server fetched from an MCP server while producing
                this response. Send the assistant message back unchanged, this block
                included, so later requests use this listing instead of asking the MCP
                server again.

                - `type: "mcp_tool_listing"`

                  default: mcp_tool_listing

                - `mcp_server_name: string`

                - `tools: array of BetaMCPTool`

                  - `input_schema: map[unknown]`

                  - `name: string`

                  - `description: optional string`

            - `context_management: BetaContextManagementResponse or null`

              Context management response.

              Information about context management strategies applied during the request.

              - `applied_edits: array of BetaClearToolUses20250919EditResponse or BetaClearThinking20251015EditResponse`

                List of context management edits that were applied.

                - `BetaClearToolUses20250919EditResponse object`

                  - `type: "clear_tool_uses_20250919"`

                    The type of context management edit applied.

                    default: clear_tool_uses_20250919

                  - `cleared_input_tokens: number`

                    Number of input tokens cleared by this edit.

                    minimum: 0

                  - `cleared_tool_uses: number`

                    Number of tool uses that were cleared.

                    minimum: 0

                - `BetaClearThinking20251015EditResponse object`

                  - `type: "clear_thinking_20251015"`

                    The type of context management edit applied.

                    default: clear_thinking_20251015

                  - `cleared_input_tokens: number`

                    Number of input tokens cleared by this edit.

                    minimum: 0

                  - `cleared_thinking_turns: number`

                    Number of thinking turns that were cleared.

                    minimum: 0

            - `diagnostics: BetaDiagnostics or null`

              Request-level diagnostics. `null` when the request did not supply `diagnostics`, or when it did and no prompt-cache divergence was detected.

              - `cache_miss_reason: BetaCacheMissReason or null`

                Explains why the prompt cache could not fully reuse the prefix from the request identified by `diagnostics.previous_message_id`. `null` means diagnosis is still pending — the response was serialized before the background comparison completed.

                - `BetaCacheMissModelChanged object`

                  A `cache_miss_reason` for a request whose `model` or `speed` differs from the previous request's.

                  See the [cache diagnostics guide](https://platform.claude.com/docs/en/build-with-claude/cache-diagnostics?sdk=http#cache-miss-reason-types) to learn what to change for each reason.

                  - `type: "model_changed"`

                    default: model_changed

                  - `cache_missed_input_tokens: number`

                    Approximate number of input tokens that would have been read from cache had the prefix matched the previous request.

                - `BetaCacheMissSystemChanged object`

                  A `cache_miss_reason` for a request whose `system` differs from the previous request's.

                  See the [cache diagnostics guide](https://platform.claude.com/docs/en/build-with-claude/cache-diagnostics?sdk=http#cache-miss-reason-types) to learn what to change for each reason.

                  - `type: "system_changed"`

                    default: system_changed

                  - `cache_missed_input_tokens: number`

                    Approximate number of input tokens that would have been read from cache had the prefix matched the previous request.

                - `BetaCacheMissToolsChanged object`

                  A `cache_miss_reason` for a request whose `tools` differ from the previous request's, for example because tools were added, removed, or reordered.

                  See the [cache diagnostics guide](https://platform.claude.com/docs/en/build-with-claude/cache-diagnostics?sdk=http#cache-miss-reason-types) to learn what to change for each reason.

                  - `type: "tools_changed"`

                    default: tools_changed

                  - `cache_missed_input_tokens: number`

                    Approximate number of input tokens that would have been read from cache had the prefix matched the previous request.

                - `BetaCacheMissMessagesChanged object`

                  A `cache_miss_reason` for a request whose `messages` differ from the previous request's in an earlier entry, instead of only having entries appended. The `model`, `system`, and `tools` match.

                  See the [cache diagnostics guide](https://platform.claude.com/docs/en/build-with-claude/cache-diagnostics?sdk=http#cache-miss-reason-types) to learn what to change for each reason.

                  - `type: "messages_changed"`

                    default: messages_changed

                  - `cache_missed_input_tokens: number`

                    Approximate number of input tokens that would have been read from cache had the prefix matched the previous request.

                - `BetaCacheMissPreviousMessageNotFound object`

                  A `cache_miss_reason` for when the API doesn't have a stored record of the request that `diagnostics.previous_message_id` references.

                  This doesn't mean that this request changed.

                  See the [cache diagnostics guide](https://platform.claude.com/docs/en/build-with-claude/cache-diagnostics?sdk=http#cache-miss-reason-types) to learn what to change for each reason.

                  - `type: "previous_message_not_found"`

                    default: previous_message_not_found

                - `BetaCacheMissUnavailable object`

                  A `cache_miss_reason` for when the API can't give a diagnosis. The request itself was processed normally.

                  This includes a request whose `model`, `system`, and `tools` match the previous request's but whose other prompt-affecting parameters, such as `thinking` or `tool_choice`, differ.

                  See the [cache diagnostics guide](https://platform.claude.com/docs/en/build-with-claude/cache-diagnostics?sdk=http#cache-miss-reason-types) to learn what to change for each reason.

                  - `type: "unavailable"`

                    default: unavailable

            - `model: Model`

              The model that will complete your prompt.

              See [models](https://docs.anthropic.com/en/docs/models-overview) for additional details and options.

            - `role: "assistant"`

              Conversational role of the generated message.

              This will always be `"assistant"`.

              default: assistant

            - `stop_details: BetaStopDetails or null`

              Structured information about why model output stopped.

              This is `null` when the `stop_reason` has no additional detail to report.

              - `BetaRefusalStopDetails object`

                Structured information about a refusal.

                - `type: "refusal"`

                  default: refusal

                - `category: "cyber" or "bio" or "frontier_llm" or 3 more or null`

                  The policy category that triggered the refusal.

                  `null` when the refusal doesn't map to a named category.

                  - `"cyber"`

                    The request could enable cyber harm, such as malware or exploit development. Benign cybersecurity work can also trigger this category.

                  - `"bio"`

                    The request could enable biological harm, such as dangerous lab methods. Beneficial life sciences work can also trigger this category.

                  - `"frontier_llm"`

                    The request may involve work that could speed up frontier AI development. Adjacent AI research work can also trigger this category.

                  - `"reasoning_extraction"`

                    The request asks the model to reproduce its internal reasoning in the response text. To get reasoning in a structured form instead, use [adaptive thinking](https://platform.claude.com/docs/en/build-with-claude/adaptive-thinking?sdk=http).

                  - `"general_harms"`

                    The request could be related to an area that was determined as harmful. Benign work might sometimes trigger this category.

                  - `"cryptanalysis"`

                    The request could help with research aimed at breaking widely used cryptography deployed in real-world systems, including legacy or deprecated schemes, or at solving the math problems that this cryptography relies on. Benign math and cybersecurity work can also trigger this category.

                - `explanation: string or null`

                  Human-readable explanation of the refusal.

                  This text is not guaranteed to be stable. `null` when no explanation is available for the category.

                - `fallback_credit_token: string or null`

                  Opaque code that refunds the cache-miss cost when retrying this refused
                  request on the fallback model. Pass it as `fallback_credit_token` on the
                  retry request. Expires 5 minutes after the refusal.

                  The retry is sent either with the same request body (`system`, `messages`,
                  `tools`, and other render-shaping fields), or with the same body plus one
                  appended `assistant` message whose content is the partial text (with any
                  trailing whitespace stripped from the final text block) and paired
                  server-tool blocks from this refusal — which also authorizes that
                  appended turn as an assistant-prefill continuation on models that otherwise
                  disallow prefill. A token minted mid-server-tool-loop whose partial content
                  was continuable may only be redeemed the second way — if a same-body retry
                  is rejected with a 400 saying the token must be redeemed by continuing the
                  partial response, retry the second way instead. Either way: same workspace,
                  same platform; a mismatch is a 400. Resending a token for an already-warm
                  prefix is permitted but yields no additional credit.

                  `null` when the refused model isn't eligible for a fallback credit.

                - `fallback_has_prefill_claim: boolean or null`

                  Whether the accompanying `fallback_credit_token` may be redeemed with the
                  appended-assistant retry form. Only set when `fallback_credit_token` is
                  present.

                  `true`: retry by resending the same request body plus one appended
                  `assistant` message whose content is this response's `content` with any
                  trailing whitespace stripped from the final text block and unpaired
                  `tool_use` blocks omitted (the same appended-turn shape described on
                  `fallback_credit_token`), with the token attached. `false`: retry by
                  resending the original request body unchanged, with the token attached —
                  the appended-assistant form is not available for this refusal (no
                  continuable partial content, or the request uses `output_format` or a
                  `tool_choice` that forces tool use). One exception: when the request used
                  `output_format` or a forced `tool_choice` and the refusal arrived after
                  server tools (including MCP connector tools) had already executed, the
                  token may not be redeemable by either retry form; if the exact-body retry
                  is then rejected with a 400 saying the token must be redeemed by
                  continuing the partial response, discard the token and retry without it.

                  Advisory: if an appended-assistant retry is rejected with a 400 despite
                  `true`, fall back to resending the original request body with the token.

                - `recommended_model: string or null`

                  The server's suggested retry target for this refusal. Populated when a fallback attempt could not be made (the fallback model's rate limit was exhausted, or it was overloaded); names the fallback model the caller can retry directly. Null otherwise.

                - `resumption: BetaRefusalStopDetailsResumption or null`

                  Whether another model can take over the turn with a token. `null` when the request does not enable `resumption`. When it is set, `fallback_credit_token` and `fallback_has_prefill_claim` are `null`.

                  - `BetaResumptionAvailableOnOtherModel object`

                    This refusal has a token for another model.

                    - `type: "available_on_other_model"`

                      default: available_on_other_model

                    - `token: string`

                      Opaque token that lets another model take over the turn. Send the request again with `model` set to a permitted fallback target of the model that refused, without `fallbacks`, and with `resumption` set to `{"type": "enabled", "token": "..."}`, using this value as the token. To continue the turn, end `messages` in all of the complete blocks of the turn. To start again, send none of them. The token expires 5 minutes after the refusal.

                  - `BetaResumptionUnavailable object`

                    This stop has no token.

                    - `type: "unavailable"`

                      default: unavailable

              - `BetaPauseStopDetails object`

                The server paused the turn. The caller continues it by sending the request again with the response's content at the end of `messages` in an `assistant` message. That request also sends the token, or disables `resumption`.

                - `type: "pause_turn"`

                  default: pause_turn

                - `resumption: BetaStopDetailsResumption`

                  Whether this stop has a token.

                  - `BetaResumptionAvailable object`

                    This stop has a token.

                    - `type: "available"`

                      default: available

                    - `token: string`

                      Opaque token that continues the turn. Send the request again with the response's content at the end of `messages` in an `assistant` message, and `resumption` set to `{"type": "enabled", "token": "..."}`, using this value as the token.

                      Store the token and send it back unchanged, within 24 hours. It can be far larger than the rest of the response, and its size and encoding can change.

                  - `BetaResumptionUnavailable object`

                    This stop has no token.

              - `BetaMaxTokensStopDetails object`

                The response reached `max_tokens`.

                - `type: "max_tokens"`

                  default: max_tokens

                - `resumption: BetaStopDetailsResumption`

                  Whether this stop has a token.

              - `BetaServerTimeoutStopDetails object`

                The response reached the server timeout.

                - `type: "server_timeout"`

                  default: server_timeout

                - `resumption: BetaStopDetailsResumption`

                  Whether this stop has a token.

              - `BetaEndTurnStopDetails object`

                The model reached a natural stopping point.

                - `type: "end_turn"`

                  default: end_turn

              - `BetaToolUseStopDetails object`

                The model called one or more tools.

                - `type: "tool_use"`

                  default: tool_use

              - `BetaStopSequenceStopDetails object`

                The model wrote a stop sequence.

                - `type: "stop_sequence"`

                  default: stop_sequence

              - `BetaCompactionStopDetails object`

                The server compacted the conversation.

                - `type: "compaction"`

                  default: compaction

              - `BetaModelContextWindowExceededStopDetails object`

                The turn filled the model's context window.

                - `type: "model_context_window_exceeded"`

                  default: model_context_window_exceeded

              - `BetaSchemaEnforcementFailedStopDetails object`

                The model's output didn't match your schema.

                - `type: "schema_enforcement_failed"`

                  default: schema_enforcement_failed

            - `stop_reason: BetaStopReason or null`

              The reason the response stopped.

              Possible values:

              * `"end_turn"`: The model reached a natural stopping point.
              * `"max_tokens"`: The response reached your `max_tokens` limit or the model's maximum.
              * `"stop_sequence"`: The model generated one of your `stop_sequences`.
              * `"tool_use"`: The model called one or more tools.
              * `"pause_turn"`: The API paused a long-running turn. To continue, send the response back as-is in another request.
              * `"refusal"`: Streaming classifiers intervened to handle a possible policy violation.
              * `"model_context_window_exceeded"`: The model reached its context window limit.
              * `"schema_enforcement_failed"`: The model's output didn't match the schema of your output format or strict tool. Discard the response, and don't run its tool calls.

              This value is null only in the `message_start` event of a streaming response.

              - `"end_turn"`

              - `"max_tokens"`

              - `"stop_sequence"`

              - `"tool_use"`

              - `"pause_turn"`

              - `"server_timeout"`

              - `"compaction"`

              - `"refusal"`

              - `"model_context_window_exceeded"`

              - `"schema_enforcement_failed"`

            - `stop_sequence: string or null`

              Which custom stop sequence was generated, if any.

              This value will be a non-null string if one of your custom stop sequences was generated.

            - `usage: BetaUsage`

              Billing and rate-limit usage.

              Anthropic's API bills and rate-limits by token counts, as tokens represent the underlying cost to our systems.

              Under the hood, the API transforms requests into a format suitable for the model. The model's output then goes through a parsing stage before becoming an API response. As a result, the token counts in `usage` will not match one-to-one with the exact visible content of an API request or response.

              For example, `output_tokens` will be non-zero, even for an empty string response from Claude.

              Total input tokens in a request is the summation of `input_tokens`, `cache_creation_input_tokens`, and `cache_read_input_tokens`.

              - `cache_creation: BetaCacheCreation or null`

                Breakdown of cached tokens by TTL

                - `ephemeral_1h_input_tokens: number`

                  The number of input tokens used to create the 1 hour cache entry.

                  default: 0, minimum: 0

                - `ephemeral_5m_input_tokens: number`

                  The number of input tokens used to create the 5 minute cache entry.

                  default: 0, minimum: 0

              - `cache_creation_input_tokens: number or null`

                The number of input tokens used to create the cache entry.

                minimum: 0

              - `cache_read_input_tokens: number or null`

                The number of input tokens read from the cache.

                minimum: 0

              - `fallback_credit: BetaFallbackCreditUsage or null`

                Outcome of the `fallback_credit_token` presented on this request.

                Present on every response to a non-batch request that carried a
                `fallback_credit_token`, in either redemption mode; absent otherwise (batch
                items accept and ignore the token and carry no outcome object).

                - `status: BetaFallbackCreditRedeemed or BetaFallbackCreditNotApplied`

                  Whether the fallback-credit reprice was applied to this response's billing.

                  A union discriminated on `type`. `redeemed`: the retry is billed as if
                  the conversation had been on the retry model all along — including when the
                  resulting shift is zero because there was nothing to move. `not_applied`:
                  no reprice was applied; the arm's `reason` says why.

                  - `BetaFallbackCreditRedeemed object`

                    The reprice was applied: the retry is billed as if the conversation
                    had been on the retry model all along.

                    - `type: "redeemed"`

                      default: redeemed

                  - `BetaFallbackCreditNotApplied object`

                    No reprice was applied; `reason` says why.

                    - `type: "not_applied"`

                      default: not_applied

                    - `reason: "body_mismatch" or "continuation_excluded" or "continuation_only" or 9 more`

                      Why the reprice was not applied.

                      A closed enum; additions to the redemption-check vocabulary arrive as
                      deliberate schema updates.

                      - `"body_mismatch"`

                      - `"continuation_excluded"`

                      - `"continuation_only"`

                      - `"expired"`

                      - `"invalid_target_model"`

                      - `"not_enabled"`

                      - `"reprice_unavailable"`

                      - `"temporarily_unavailable"`

                      - `"variant_fields_present"`

                      - `"wrong_organization"`

                      - `"wrong_platform"`

                      - `"wrong_workspace"`

                    - `remove_to_redeem: optional array of string or null`

                      Request fields to remove before retrying, so the retry can redeem this
                      token.

                      Present exactly when `reason` is `variant_fields_present` — never null,
                      never an empty array; absent otherwise. Fields are named only from your own request, and only after
                      the sealed variant hash matched. A served best-effort retry has already
                      been billed at normal price; nothing redeems retroactively, but a corrected
                      re-send inside the token's five-minute window can still redeem.

              - `inference_geo: string or null`

                The geographic region where inference was performed for this request.

              - `input_tokens: number`

                The number of input tokens which were used.

                minimum: 0

              - `iterations: BetaIterationsUsage or null`

                Per-iteration token usage breakdown.

                Each entry represents one sampling iteration, with its own input/output token counts and cache statistics, discriminated by `type`. For `message` entries (model sampling iterations, such as the turns of a server-side tool use loop), this allows you to:

                - Calculate the context window size from the last `message` entry
                - Understand token accumulation across server-side tool use loops

                A `compaction` entry reports the token usage of the compaction operation itself — the server-side request that summarizes the context being closed — NOT the size of the context that was compacted away, and its token counts can be much smaller than that closed context (for example, a compaction that closes a ~200k-token context can report only a few thousand tokens). Do not derive the context window size from a `compaction` entry, even when it is the last entry. A `compaction` entry's tokens are not included in the top-level `usage` fields. When an input-token trigger is in effect (the default — 150,000 tokens unless configured otherwise), each `compaction` entry closes a context that had reached at least that threshold, though the context can exceed it by the final iteration's output and tool results.

                - `BetaMessageIterationUsage object`

                  Token usage for a sampling iteration.

                  - `type: "message"`

                    Usage for a sampling iteration

                    default: message

                  - `cache_creation: BetaCacheCreation or null`

                    Breakdown of cached tokens by TTL

                  - `cache_creation_input_tokens: number`

                    The number of input tokens used to create the cache entry.

                    default: 0, minimum: 0

                  - `cache_read_input_tokens: number`

                    The number of input tokens read from the cache.

                    default: 0, minimum: 0

                  - `input_tokens: number`

                    The number of input tokens which were used.

                    minimum: 0

                  - `model: Model or null`

                    The model that will complete your prompt.

                    See [models](https://docs.anthropic.com/en/docs/models-overview) for additional details and options.

                  - `output_tokens: number`

                    The number of output tokens which were used.

                    minimum: 0

                - `BetaCompactionIterationUsage object`

                  Token usage for a compaction iteration.

                  - `type: "compaction"`

                    Usage for a compaction iteration

                    default: compaction

                  - `cache_creation: BetaCacheCreation or null`

                    Breakdown of cached tokens by TTL

                  - `cache_creation_input_tokens: number`

                    The number of input tokens used to create the cache entry.

                    default: 0, minimum: 0

                  - `cache_read_input_tokens: number`

                    The number of input tokens read from the cache.

                    default: 0, minimum: 0

                  - `input_tokens: number`

                    The number of input tokens which were used.

                    minimum: 0

                  - `output_tokens: number`

                    The number of output tokens which were used.

                    minimum: 0

                - `BetaAdvisorMessageIterationUsage object`

                  Token usage for an advisor sub-inference iteration.

                  - `type: "advisor_message"`

                    Usage for an advisor sub-inference iteration

                    default: advisor_message

                  - `cache_creation: BetaCacheCreation or null`

                    Breakdown of cached tokens by TTL

                  - `cache_creation_input_tokens: number`

                    The number of input tokens used to create the cache entry.

                    default: 0, minimum: 0

                  - `cache_read_input_tokens: number`

                    The number of input tokens read from the cache.

                    default: 0, minimum: 0

                  - `input_tokens: number`

                    The number of input tokens which were used.

                    minimum: 0

                  - `model: Model`

                    The model that will complete your prompt.

                    See [models](https://docs.anthropic.com/en/docs/models-overview) for additional details and options.

                  - `output_tokens: number`

                    The number of output tokens which were used.

                    minimum: 0

                - `BetaFallbackMessageIterationUsage object`

                  Token usage for the fallback-model attempt of a server-side fallback request.

                  The terminal entry of a fallback-served turn: when a fallback hop's
                  output is the returned message, the entry for the iteration that
                  completed it carries this type in place of `message`. A declined hop
                  and the serving hop's earlier tool-loop iterations produce `message`
                  entries. Whether a fallback model served the response is signalled by
                  the presence of this entry in `usage.iterations`.

                  - `type: "fallback_message"`

                    Usage for the fallback-model attempt that served the response

                    default: fallback_message

                  - `cache_creation: BetaCacheCreation or null`

                    Breakdown of cached tokens by TTL

                  - `cache_creation_input_tokens: number`

                    The number of input tokens used to create the cache entry.

                    default: 0, minimum: 0

                  - `cache_read_input_tokens: number`

                    The number of input tokens read from the cache.

                    default: 0, minimum: 0

                  - `input_tokens: number`

                    The number of input tokens which were used.

                    minimum: 0

                  - `model: Model`

                    The model that will complete your prompt.

                    See [models](https://docs.anthropic.com/en/docs/models-overview) for additional details and options.

                  - `output_tokens: number`

                    The number of output tokens which were used.

                    minimum: 0

              - `output_tokens: number`

                The number of output tokens which were used.

                minimum: 0

              - `output_tokens_details: BetaOutputTokensDetails or null`

                Breakdown of output tokens by category.

                `output_tokens` remains the inclusive, authoritative total used for billing.
                This object provides a read-only decomposition for observability — for example,
                how many of the billed output tokens were spent on internal reasoning that may
                have been summarized before being returned to you.

                - `thinking_tokens: number`

                  Number of output tokens the model generated as internal reasoning, including
                  the thinking-block delimiter tokens.

                  Reflects the raw reasoning the model produced, not the (possibly shorter)
                  summarized thinking text returned in the response body. It may differ from the model's exact
                  generation count by a small number of tokens. Always ≤ `output_tokens`;
                  `output_tokens - thinking_tokens` approximates the non-reasoning output.

                  default: 0, minimum: 0

              - `server_tool_use: BetaServerToolUsage or null`

                The number of server tool requests.

                - `web_fetch_requests: number`

                  The number of web fetch tool requests.

                  default: 0, minimum: 0

                - `web_search_requests: number`

                  The number of web search tool requests.

                  default: 0, minimum: 0

              - `service_tier: "standard" or "priority" or "batch" or null`

                If the request used the priority, standard, or batch tier.

                - `"standard"`

                - `"priority"`

                - `"batch"`

              - `speed: "standard" or "fast" or null`

                The inference speed mode used for this request.

                - `"standard"`

                - `"fast"`

            - `incomplete_content: optional array of BetaIncompleteContentBlock`

              The block that was left out of `content` because the response stopped before the block finished. `[]` when no block was left out or the block is not shown, and in `message_start`: a streaming client builds the list from the block that closes with `incomplete: true`. Do not send an item back in a request.

              - `BetaIncompleteTextBlock object`

                - `type: "incomplete_text"`

                  default: incomplete_text

                - `citations: array of BetaTextCitation or null`

                  - `BetaCitationCharLocation object`

                  - `BetaCitationPageLocation object`

                  - `BetaCitationContentBlockLocation object`

                  - `BetaCitationsWebSearchResultLocation object`

                  - `BetaCitationSearchResultLocation object`

                - `text: string`

              - `BetaIncompleteThinkingBlock object`

                - `type: "incomplete_thinking"`

                  default: incomplete_thinking

                - `thinking: string`

              - `BetaIncompleteToolUseBlock object`

                - `type: "incomplete_tool_use"`

                  default: incomplete_tool_use

                - `name: string`

                - `partial_json: string`

                  The input so far. It can be empty, and it can be invalid JSON.

                - `tool_use_id: string`

                - `toolset_name: string or null`

                - `caller: optional BetaToolUseCaller`

                  Which party invoked the tool call: the model directly, or a server tool on its behalf.

                  - `BetaDirectCaller object`

                    Tool invocation directly from the model.

                  - `BetaServerToolCaller object`

                    Tool invocation generated by a server-side tool.

                  - `BetaServerToolCaller20260120 object`

              - `BetaIncompleteServerToolUseBlock object`

                - `type: "incomplete_server_tool_use"`

                  default: incomplete_server_tool_use

                - `name: string`

                - `partial_json: string`

                  The input so far. It can be empty, and it can be invalid JSON.

                - `tool_use_id: string`

                - `caller: optional BetaToolUseCaller`

                  Which party invoked the tool call: the model directly, or a server tool on its behalf.

              - `BetaIncompleteMCPToolUseBlock object`

                - `type: "incomplete_mcp_tool_use"`

                  default: incomplete_mcp_tool_use

                - `name: string`

                - `partial_json: string`

                  The input so far. It can be empty, and it can be invalid JSON.

                - `server_name: string`

                - `tool_use_id: string`

            - `input_transformations: optional array of BetaInputTransformation or null`

              Changes the API made to the request's input before showing it to the model,
              and blocks that failed a binding check but were left unchanged: one entry per
              block, in request order. Two entry types today. `thinking_dropped` — a
              `thinking`, `redacted_thinking` or `connector_text` block from the request's
              `messages` that was removed from the prompt instead of being shown to the
              model because it failed a binding check. `thinking_mismatch_allowed` — a
              `thinking` or `redacted_thinking` block that failed the conversation check
              (the conversation before it differs from the one it was created in, or it
              carries no record of one on a model that requires it) and was shown to the
              model all the same, because that check is not enforced for this request.
              More entry types may be added over time; ignore types you do not recognize.

              Requires `anthropic-beta: thinking-binding-controls-2026-08-01`. With this
              header, models that support extended thinking always return this array, even
              if it's empty (`[]`). Without the header, the API can still remove blocks but
              won't report them. Removed blocks don't count toward `usage.input_tokens`;
              blocks left in place do. When streaming, the array arrives in `message_start`.
              If a `message_delta` event sends the array again, use the last copy. After a
              mid-stream server-side model fallback, that copy lists the entries for the
              model that served the response.

              - `BetaThinkingDroppedInputTransformation object`

                - `type: "thinking_dropped"`

                  Always `thinking_dropped` for this entry type.

                  default: thinking_dropped

                - `path: string`

                  Where the removed block was in your request, as `messages.{i}.content.{j}`:
                  `i` indexes the `messages` array you sent and `j` that message's `content`
                  array — the same form error messages use.

                - `reason: "model_binding_mismatch" or "prefix_binding_mismatch" or "organization_binding_mismatch" or "end_user_binding_mismatch"`

                  Which binding check removed the block: `model_binding_mismatch` — it was
                  created by a model whose reasoning the requested model may not read;
                  `prefix_binding_mismatch` — the conversation before it differs from the
                  conversation it was created in (the rest of that turn's consecutive thinking
                  blocks are removed with it, each with this reason);
                  `organization_binding_mismatch` — it was created under a different
                  organization (an Anthropic organization, AWS account or Google Cloud project)
                  and this organization is not one of its additional organizations;
                  `end_user_binding_mismatch` — it was created for a different end user, or
                  was removed by the consumer-organization binding. A block that would fail
                  several checks reports one reason, in this order of precedence:
                  `organization_binding_mismatch`, `end_user_binding_mismatch`,
                  `model_binding_mismatch`, `prefix_binding_mismatch`.

                  - `"model_binding_mismatch"`

                  - `"prefix_binding_mismatch"`

                  - `"organization_binding_mismatch"`

                  - `"end_user_binding_mismatch"`

              - `BetaThinkingMismatchAllowedInputTransformation object`

                - `type: "thinking_mismatch_allowed"`

                  Always `thinking_mismatch_allowed` for this entry type.

                  default: thinking_mismatch_allowed

                - `path: string`

                  Where the block is in your request, as `messages.{i}.content.{j}`:
                  `i` indexes the `messages` array you sent and `j` that message's `content`
                  array — the same form error messages use.

                - `reason: "model_binding_mismatch" or "prefix_binding_mismatch" or "organization_binding_mismatch" or "end_user_binding_mismatch"`

                  Which binding check the block failed; the block was shown to the model all
                  the same. Always `prefix_binding_mismatch` today — the conversation before
                  the block differs from the conversation it was created in, or the block
                  carries no record of one on a model that requires it. Were the check
                  enforced for this request, the block would have been removed or the request
                  rejected (`thinking.block_binding.prefix_mismatch_behavior`). A removal also
                  takes the rest of that turn's consecutive thinking blocks, whereas here each
                  block is checked on its own, so `thinking_mismatch_allowed` entries are a
                  lower bound on what enforcement would remove.

                  - `"model_binding_mismatch"`

                  - `"prefix_binding_mismatch"`

                  - `"organization_binding_mismatch"`

                  - `"end_user_binding_mismatch"`

      - `content_unavailable_reason: BetaComplianceReviewContentUnavailableReason or null`

        Why `content` is null. Null when `content` is set. New types can appear, so accept a type that you don't know.

        - `BetaComplianceReviewContentNotCaptured object`

          No copy of the message was stored.

          - `type: "not_captured"`

        - `BetaComplianceReviewStoredCopyUnavailable object`

          A copy of the message was stored and can't be returned.

          - `type: "stored_copy_unavailable"`

      - `message_id: string`

        The ID of the message, such as `msg_...`.

      - `model: string or null`

        The model that the call named. Null when none was recorded.

  - `item_id: string`

    The ID of the item. For a message, its own ID, such as `msg_...`.

  - `organization_id: string`

    The UUID of the organization that the item belongs to. For a message, the organization that sent it.

  - `read_reason: BetaComplianceReviewReadReason`

    Why the item is readable. New types can appear, so accept a type that you don't know.

    - `BetaComplianceReviewSafeguardsReason object`

      Anthropic flagged the item for your organization to review.

      - `type: "safeguards_review"`

  - `user_profile_id: string or null`

    The ID of the user profile that the item was attributed to (`uprof_...`). Null when none was recorded.

  - `workspace_id: string or null`

    The ID of the workspace (`wrkspc_...`). Null when the item isn't attributed to a workspace.

### Example

```bash
curl https://api.anthropic.com/v1/compliance/review/items/$ITEM_ID \
    -H 'anthropic-version: 2026-10-21' \
    -H "Authorization: Bearer $ANTHROPIC_API_KEY"
```

#### Response (200)

```json
{
  "actor": {
    "email_address": "email_address",
    "type": "user_actor",
    "user_id": "user_id"
  },
  "content_expires_at": "2019-12-27T18:11:19.117Z",
  "created_at": "2019-12-27T18:11:19.117Z",
  "details": {
    "content": {
      "request": {
        "foo": "bar"
      },
      "response": {
        "id": "msg_013Zva2CMHLNnXjNJJKqJ2EF",
        "container": {
          "id": "container_011CpZohnwH4vuy7gazohgSP",
          "expires_at": "2019-12-27T18:11:19.117Z",
          "skills": [
            {
              "skill_id": "pdf",
              "type": "anthropic",
              "version": "latest"
            }
          ]
        },
        "content": [
          {
            "citations": null,
            "text": "Hi! My name is Claude.",
            "type": "text"
          }
        ],
        "context_management": {
          "applied_edits": [
            {
              "cleared_input_tokens": 0,
              "cleared_tool_uses": 0,
              "type": "clear_tool_uses_20250919"
            }
          ]
        },
        "diagnostics": null,
        "model": "claude-opus-5-5",
        "role": "assistant",
        "stop_details": null,
        "stop_reason": "end_turn",
        "stop_sequence": null,
        "type": "message",
        "usage": {
          "cache_creation": {
            "ephemeral_1h_input_tokens": 0,
            "ephemeral_5m_input_tokens": 0
          },
          "cache_creation_input_tokens": 2051,
          "cache_read_input_tokens": 2051,
          "fallback_credit": {
            "status": {
              "type": "redeemed"
            }
          },
          "inference_geo": "global",
          "input_tokens": 2095,
          "iterations": [
            {
              "cache_creation": {
                "ephemeral_1h_input_tokens": 0,
                "ephemeral_5m_input_tokens": 0
              },
              "cache_creation_input_tokens": 0,
              "cache_read_input_tokens": 0,
              "input_tokens": 0,
              "model": "claude-opus-5-6",
              "output_tokens": 0,
              "type": "message"
            }
          ],
          "output_tokens": 503,
          "output_tokens_details": {
            "thinking_tokens": 0
          },
          "server_tool_use": {
            "web_fetch_requests": 2,
            "web_search_requests": 0
          },
          "service_tier": "standard",
          "speed": "standard"
        },
        "incomplete_content": [
          {
            "citations": [
              {
                "cited_text": "The grass is green. The sky is blue.",
                "document_index": 0,
                "document_title": "My Document",
                "end_char_index": 36,
                "file_id": "file_011CNha8iCJcU1wXNR6q4V8w",
                "start_char_index": 0,
                "type": "char_location"
              }
            ],
            "text": "text",
            "type": "incomplete_text"
          }
        ],
        "input_transformations": []
      },
      "type": "create_message"
    },
    "content_unavailable_reason": {
      "type": "not_captured"
    },
    "message_id": "message_id",
    "model": "model",
    "type": "message"
  },
  "item_id": "item_id",
  "organization_id": "organization_id",
  "read_reason": {
    "type": "safeguards_review"
  },
  "type": "compliance_review_item",
  "user_profile_id": "user_profile_id",
  "workspace_id": "workspace_id"
}
```

### Example (Claude Platform on AWS)

```bash
curl https://aws-external-anthropic.$AWS_REGION.api.aws/v1/compliance/review/items/$ITEM_ID \
    -H 'anthropic-version: 2026-10-21' \
    --aws-sigv4 "aws:amz:$AWS_REGION:aws-external-anthropic" \
    --user "$AWS_ACCESS_KEY_ID:$AWS_SECRET_ACCESS_KEY" \
    -H "x-amz-security-token: $AWS_SESSION_TOKEN" \
    -H "anthropic-workspace-id: $ANTHROPIC_AWS_WORKSPACE_ID"
```

### Example (Google Cloud, Anthropic managed)

```bash
curl https://claude.googleapis.com/v1/projects/$ANTHROPIC_GOOGLE_CLOUD_PROJECT/locations/global/claudeOrganization/invoke/v1/compliance/review/items/$ITEM_ID \
    -H 'anthropic-version: 2026-10-21' \
    -H "Authorization: Bearer $(gcloud auth application-default print-access-token)"
```

## Domain types

### Beta Compliance Review Actor

- `BetaComplianceReviewActor = BetaComplianceReviewUserActor or BetaComplianceReviewAPIActor or BetaComplianceReviewServiceAccountActor or BetaComplianceReviewFederatedActor`

  Who a message is attributed to.

  - `BetaComplianceReviewUserActor object`

    A user: the signed-in user who sent the message, the user that the sending API key is linked to, or the creator of a key in a Claude Code Workspace.

    - `type: "user_actor"`

    - `email_address: string or null`

      The user's email address. Set only for a current member of an organization that the API key can read.

    - `user_id: string`

      The ID of the user (`user_...`).

  - `BetaComplianceReviewAPIActor object`

    An API key, when the message is attributed to no user or service account.

    - `type: "api_actor"`

    - `api_key_id: string`

      The ID of the API key (`apikey_...`).

  - `BetaComplianceReviewServiceAccountActor object`

    A service account.

    - `type: "service_account_actor"`

    - `service_account_id: string`

      The ID of the service account (`svac_...`).

  - `BetaComplianceReviewFederatedActor object`

    The cloud identity that sent the message through Claude Models on Google Cloud (Anthropic managed) or Claude Platform on AWS.

    - `type: "federated_actor"`

    - `provider: BetaComplianceReviewFederatedActorProvider`

      The cloud account that the identity called from. New types can appear, so accept a type that you don't know.

      - `BetaComplianceReviewAWSProvider object`

        An AWS account.

        - `type: "aws"`

        - `account_id: string`

          The ID of the AWS account.

        - `signed_principal: string`

          The ARN of the caller's IAM principal, which AWS signed.

      - `BetaComplianceReviewGCPProvider object`

        A Google Cloud project.

        - `type: "gcp"`

        - `project_number: string`

          The number of the Google Cloud project.

    - `subject: string`

      The identity, as its cloud names it. On AWS, the ARN of the caller's session, or of its IAM principal when there is none. The last part of a role session's ARN is the session name, which the caller may have chosen. AWS signed `provider.signed_principal`.

### Beta Compliance Review API Actor

- `BetaComplianceReviewAPIActor object`

  An API key, when the message is attributed to no user or service account.

  - `type: "api_actor"`

  - `api_key_id: string`

    The ID of the API key (`apikey_...`).

### Beta Compliance Review AWS Provider

- `BetaComplianceReviewAWSProvider object`

  An AWS account.

  - `type: "aws"`

  - `account_id: string`

    The ID of the AWS account.

  - `signed_principal: string`

    The ARN of the caller's IAM principal, which AWS signed.

### Beta Compliance Review Content Not Captured

- `BetaComplianceReviewContentNotCaptured object`

  No copy of the message was stored.

  - `type: "not_captured"`

### Beta Compliance Review Content Unavailable Reason

- `BetaComplianceReviewContentUnavailableReason = BetaComplianceReviewContentNotCaptured or BetaComplianceReviewStoredCopyUnavailable`

  Why a message's content isn't returned.

  - `BetaComplianceReviewContentNotCaptured object`

    No copy of the message was stored.

    - `type: "not_captured"`

  - `BetaComplianceReviewStoredCopyUnavailable object`

    A copy of the message was stored and can't be returned.

    - `type: "stored_copy_unavailable"`

### Beta Compliance Review Create Message Content

- `BetaComplianceReviewCreateMessageContent object`

  A request to create a message, and its response.

  - `type: "create_message"`

  - `request: map[unknown]`

    The `POST /v1/messages` request body, without thinking blocks or unpublished fields. For a user's message from an Anthropic app, such as Claude Code, `system` is a placeholder.

  - `response: BetaMessage or null`

    The model's `Message`, without thinking blocks or unpublished fields. Null when no response was stored, for example because the client disconnected.

    - `type: "message"`

      Object type.

      For Messages, this is always `"message"`.

      default: message

    - `id: string`

      Unique object identifier.

      The format and length of IDs may change over time.

    - `container: BetaContainer or null`

      Information about the container used in this request.

      This will be non-null if a container tool (e.g. code execution) was used.

      - `id: string`

        Identifier for the container used in this request

      - `expires_at: string`

        The time at which the container will expire.

        format: date-time

      - `skills: array of BetaContainerSkill or null`

        Skills loaded in the container

        - `type: "anthropic" or "custom"`

          Type of skill - either 'anthropic' (built-in) or 'custom' (user-defined)

          - `"anthropic"`

          - `"custom"`

        - `skill_id: string`

          Skill ID

          minLength: 1, maxLength: 64

        - `version: string`

          The resolved version: a skill version ID for custom skills.

          minLength: 1, maxLength: 64

    - `content: array of BetaContentBlock`

      Content generated by the model.

      This is an array of content blocks, each of which has a `type` that determines its shape.

      Example:

      ```json
      [{"type": "text", "text": "Hi, I'm Claude."}]
      ```

      If the request input `messages` ended with an `assistant` turn, then the response `content` will continue directly from that last turn. You can use this to constrain the model's output.

      For example, if the input `messages` were:

      ```json
      [
        {"role": "user", "content": "What's the Greek name for Sun? (A) Sol (B) Helios (C) Sun"},
        {"role": "assistant", "content": "The best answer is ("}
      ]
      ```

      Then the response `content` might be:

      ```json
      [{"type": "text", "text": "B)"}]
      ```

      - `BetaTextBlock object`

        - `type: "text"`

          default: text

        - `citations: array of BetaTextCitation or null`

          Citations supporting the text block.

          The type of citation returned will depend on the type of document being cited. Citing a PDF results in `page_location`, plain text results in `char_location`, and content document results in `content_block_location`.

          - `BetaCitationCharLocation object`

            - `type: "char_location"`

              default: char_location

            - `cited_text: string`

            - `document_index: number`

              minimum: 0

            - `document_title: string or null`

            - `end_char_index: number`

            - `file_id: string or null`

            - `start_char_index: number`

              minimum: 0

          - `BetaCitationPageLocation object`

            - `type: "page_location"`

              default: page_location

            - `cited_text: string`

            - `document_index: number`

              minimum: 0

            - `document_title: string or null`

            - `end_page_number: number`

            - `file_id: string or null`

            - `start_page_number: number`

              minimum: 1

          - `BetaCitationContentBlockLocation object`

            - `type: "content_block_location"`

              default: content_block_location

            - `cited_text: string`

              The full text of the cited block range, concatenated.

              Always equals the contents of `content[start_block_index:end_block_index]` joined together. The text block is the minimal citable unit; this field is never a substring of a single block. Not counted toward output tokens, and not counted toward input tokens when sent back in subsequent turns.

            - `document_index: number`

              minimum: 0

            - `document_title: string or null`

            - `end_block_index: number`

              Exclusive 0-based end index of the cited block range in the source's `content` array.

              Always greater than `start_block_index`; a single-block citation has `end_block_index = start_block_index + 1`.

            - `file_id: string or null`

            - `start_block_index: number`

              0-based index of the first cited block in the source's `content` array.

              minimum: 0

          - `BetaCitationsWebSearchResultLocation object`

            - `type: "web_search_result_location"`

              default: web_search_result_location

            - `cited_text: string`

            - `encrypted_index: string`

            - `title: string or null`

              maxLength: 512

            - `url: string`

          - `BetaCitationSearchResultLocation object`

            - `type: "search_result_location"`

              default: search_result_location

            - `cited_text: string`

              The full text of the cited block range, concatenated.

              Always equals the contents of `content[start_block_index:end_block_index]` joined together. The text block is the minimal citable unit; this field is never a substring of a single block. Not counted toward output tokens, and not counted toward input tokens when sent back in subsequent turns.

            - `end_block_index: number`

              Exclusive 0-based end index of the cited block range in the source's `content` array.

              Always greater than `start_block_index`; a single-block citation has `end_block_index = start_block_index + 1`.

            - `search_result_index: number`

              0-based index of the cited search result among all `search_result` content blocks in the request, in the order they appear across messages and tool results.

              Counted separately from `document_index`; server-side web search results are not included in this count.

              minimum: 0

            - `source: string`

            - `start_block_index: number`

              0-based index of the first cited block in the source's `content` array.

              minimum: 0

            - `title: string or null`

        - `text: string`

      - `BetaThinkingBlock object`

        - `type: "thinking"`

          default: thinking

        - `signature: string`

          A value used to verify that this thinking block was generated by Claude when it is passed back to the API.

          This is an opaque field and should not be interpreted or parsed. When passing thinking blocks back to the API (required when using tools with extended thinking), pass them back exactly as received, with this field intact.

          See [extended thinking](https://platform.claude.com/docs/en/build-with-claude/extended-thinking?sdk=http) for details.

        - `thinking: string`

          The text of Claude's thinking process for this block.

      - `BetaRedactedThinkingBlock object`

        - `type: "redacted_thinking"`

          default: redacted_thinking

        - `data: string`

          The contents of this redacted thinking block, returned when portions of the model's thinking were safety-redacted. This field is opaque and encrypted, with no readable content.

          Pass `redacted_thinking` blocks back to the API unchanged when continuing a multi-turn conversation.

          See [extended thinking](https://platform.claude.com/docs/en/build-with-claude/extended-thinking?sdk=http#redacted-thinking-blocks) for details.

      - `BetaToolUseBlock object`

        - `type: "tool_use"`

          default: tool_use

        - `id: string`

          pattern: ^[a-zA-Z0-9_-]+$

        - `input: map[unknown]`

        - `name: string`

          minLength: 1

        - `caller: optional BetaDirectCaller or BetaServerToolCaller or BetaServerToolCaller20260120`

          - `BetaDirectCaller object`

            Tool invocation directly from the model.

            - `type: "direct"`

          - `BetaServerToolCaller object`

            Tool invocation generated by a server-side tool.

            - `type: "code_execution_20250825"`

            - `tool_id: string`

              pattern: ^srvtoolu_[a-zA-Z0-9_]+$

          - `BetaServerToolCaller20260120 object`

            - `type: "code_execution_20260120"`

            - `tool_id: string`

              pattern: ^srvtoolu_[a-zA-Z0-9_]+$

        - `toolset_name: optional string or null`

          For a toolset member tool_use, the toolset family.

          minLength: 1, maxLength: 64, pattern: ^[a-zA-Z0-9_-]+$

      - `BetaServerToolUseBlock object`

        - `type: "server_tool_use"`

          default: server_tool_use

        - `id: string`

          pattern: ^srvtoolu_[a-zA-Z0-9_]+$

        - `input: map[unknown]`

        - `name: "advisor" or "web_search" or "web_fetch" or 5 more`

          - `"advisor"`

          - `"web_search"`

          - `"web_fetch"`

          - `"code_execution"`

          - `"bash_code_execution"`

          - `"text_editor_code_execution"`

          - `"tool_search_tool_regex"`

          - `"tool_search_tool_bm25"`

        - `caller: optional BetaDirectCaller or BetaServerToolCaller or BetaServerToolCaller20260120`

          - `BetaDirectCaller object`

            Tool invocation directly from the model.

          - `BetaServerToolCaller object`

            Tool invocation generated by a server-side tool.

          - `BetaServerToolCaller20260120 object`

      - `BetaWebSearchToolResultBlock object`

        - `type: "web_search_tool_result"`

          default: web_search_tool_result

        - `content: BetaWebSearchToolResultBlockContent`

          - `BetaWebSearchToolResultErrorObject object`

            - `type: "web_search_tool_result_error"`

              default: web_search_tool_result_error

            - `error_code: BetaWebSearchToolResultErrorCode`

              - `"invalid_tool_input"`

              - `"unavailable"`

              - `"max_uses_exceeded"`

              - `"too_many_requests"`

              - `"query_too_long"`

              - `"request_too_large"`

          - `array of BetaWebSearchResultBlock`

            - `type: "web_search_result"`

              default: web_search_result

            - `encrypted_content: string`

            - `page_age: string or null`

            - `title: string`

            - `url: string`

        - `tool_use_id: string`

          pattern: ^srvtoolu_[a-zA-Z0-9_]+$

        - `caller: optional BetaDirectCaller or BetaServerToolCaller or BetaServerToolCaller20260120`

          - `BetaDirectCaller object`

            Tool invocation directly from the model.

          - `BetaServerToolCaller object`

            Tool invocation generated by a server-side tool.

          - `BetaServerToolCaller20260120 object`

      - `BetaWebFetchToolResultBlock object`

        - `type: "web_fetch_tool_result"`

          default: web_fetch_tool_result

        - `content: BetaWebFetchToolResultErrorBlock or BetaWebFetchBlock`

          - `BetaWebFetchToolResultErrorBlock object`

            - `type: "web_fetch_tool_result_error"`

              default: web_fetch_tool_result_error

            - `error_code: BetaWebFetchToolResultErrorCode`

              - `"invalid_tool_input"`

              - `"url_too_long"`

              - `"url_not_allowed"`

              - `"url_not_in_prior_context"`

              - `"url_not_accessible"`

              - `"unsupported_content_type"`

              - `"too_many_requests"`

              - `"max_uses_exceeded"`

              - `"unavailable"`

              - `"content_too_large"`

          - `BetaWebFetchBlock object`

            - `type: "web_fetch_result"`

              default: web_fetch_result

            - `content: BetaDocumentBlock`

              - `type: "document"`

                default: document

              - `citations: BetaCitationConfig or null`

                Citation configuration for the document

                - `enabled: boolean`

                  default: false

              - `source: BetaBase64PDFSource or BetaPlainTextSource`

                - `BetaBase64PDFSource object`

                  - `type: "base64"`

                  - `data: string`

                    format: byte

                  - `media_type: "application/pdf"`

                - `BetaPlainTextSource object`

                  - `type: "text"`

                  - `data: string`

                  - `media_type: "text/plain"`

              - `title: string or null`

                The title of the document

            - `retrieved_at: string or null`

              ISO 8601 timestamp when the content was retrieved

            - `url: string`

              Fetched content URL

        - `tool_use_id: string`

          pattern: ^srvtoolu_[a-zA-Z0-9_]+$

        - `caller: optional BetaDirectCaller or BetaServerToolCaller or BetaServerToolCaller20260120`

          - `BetaDirectCaller object`

            Tool invocation directly from the model.

          - `BetaServerToolCaller object`

            Tool invocation generated by a server-side tool.

          - `BetaServerToolCaller20260120 object`

      - `BetaAdvisorToolResultBlock object`

        - `type: "advisor_tool_result"`

          default: advisor_tool_result

        - `content: BetaAdvisorToolResultErrorObject or BetaAdvisorResultBlock or BetaAdvisorRedactedResultBlock`

          - `BetaAdvisorToolResultErrorObject object`

            - `type: "advisor_tool_result_error"`

              default: advisor_tool_result_error

            - `error_code: "max_uses_exceeded" or "prompt_too_long" or "too_many_requests" or 4 more`

              - `"max_uses_exceeded"`

              - `"prompt_too_long"`

              - `"too_many_requests"`

              - `"overloaded"`

              - `"unavailable"`

              - `"execution_time_exceeded"`

              - `"model_not_found"`

          - `BetaAdvisorResultBlock object`

            - `type: "advisor_result"`

              default: advisor_result

            - `stop_reason: string or null`

              The advisor sub-inference's stop reason (same values as the top-level message `stop_reason`). `max_tokens` indicates the advisor's output was truncated at the tool's `max_tokens` value or the advisor model's policy cap.

            - `text: string`

          - `BetaAdvisorRedactedResultBlock object`

            - `type: "advisor_redacted_result"`

              default: advisor_redacted_result

            - `encrypted_content: string`

              Opaque blob containing the advisor's output. Round-trip verbatim; do not inspect or modify.

            - `stop_reason: string or null`

              The advisor sub-inference's stop reason (same values as the top-level message `stop_reason`).

        - `tool_use_id: string`

          pattern: ^srvtoolu_[a-zA-Z0-9_]+$

      - `BetaCodeExecutionToolResultBlock object`

        - `type: "code_execution_tool_result"`

          default: code_execution_tool_result

        - `content: BetaCodeExecutionToolResultBlockContent`

          - `BetaCodeExecutionToolResultErrorObject object`

            - `type: "code_execution_tool_result_error"`

              default: code_execution_tool_result_error

            - `error_code: BetaCodeExecutionToolResultErrorCode`

              - `"invalid_tool_input"`

              - `"unavailable"`

              - `"too_many_requests"`

              - `"execution_time_exceeded"`

          - `BetaCodeExecutionResultBlock object`

            - `type: "code_execution_result"`

              default: code_execution_result

            - `content: array of BetaCodeExecutionOutputBlock`

              - `type: "code_execution_output"`

                default: code_execution_output

              - `file_id: string`

            - `return_code: number`

            - `stderr: string`

            - `stdout: string`

          - `BetaEncryptedCodeExecutionResultBlock object`

            The output and exit code of Python code that Claude ran with the code execution tool, with standard output in encrypted form.

            The API returns this block in place of `code_execution_result` when the code called the web search tool.

            See the [programmatic tool calling guide](https://platform.claude.com/docs/en/agents-and-tools/tool-use/programmatic-tool-calling?sdk=http) to learn more about programmatic tool calling.

            - `type: "encrypted_code_execution_result"`

              default: encrypted_code_execution_result

            - `content: array of BetaCodeExecutionOutputBlock`

              - `type: "code_execution_output"`

                default: code_execution_output

              - `file_id: string`

            - `encrypted_stdout: string`

            - `return_code: number`

            - `stderr: string`

        - `tool_use_id: string`

          pattern: ^srvtoolu_[a-zA-Z0-9_]+$

      - `BetaBashCodeExecutionToolResultBlock object`

        - `type: "bash_code_execution_tool_result"`

          default: bash_code_execution_tool_result

        - `content: BetaBashCodeExecutionToolResultErrorObject or BetaBashCodeExecutionResultBlock`

          - `BetaBashCodeExecutionToolResultErrorObject object`

            - `type: "bash_code_execution_tool_result_error"`

              default: bash_code_execution_tool_result_error

            - `error_code: "invalid_tool_input" or "unavailable" or "too_many_requests" or 2 more`

              - `"invalid_tool_input"`

              - `"unavailable"`

              - `"too_many_requests"`

              - `"execution_time_exceeded"`

              - `"output_file_too_large"`

          - `BetaBashCodeExecutionResultBlock object`

            - `type: "bash_code_execution_result"`

              default: bash_code_execution_result

            - `content: array of BetaBashCodeExecutionOutputBlock`

              - `type: "bash_code_execution_output"`

                default: bash_code_execution_output

              - `file_id: string`

            - `return_code: number`

            - `stderr: string`

            - `stdout: string`

        - `tool_use_id: string`

          pattern: ^srvtoolu_[a-zA-Z0-9_]+$

      - `BetaTextEditorCodeExecutionToolResultBlock object`

        - `type: "text_editor_code_execution_tool_result"`

          default: text_editor_code_execution_tool_result

        - `content: BetaTextEditorCodeExecutionToolResultErrorObject or BetaTextEditorCodeExecutionViewResultBlock or BetaTextEditorCodeExecutionCreateResultBlock or BetaTextEditorCodeExecutionStrReplaceResultBlock`

          - `BetaTextEditorCodeExecutionToolResultErrorObject object`

            - `type: "text_editor_code_execution_tool_result_error"`

              default: text_editor_code_execution_tool_result_error

            - `error_code: "invalid_tool_input" or "unavailable" or "too_many_requests" or 2 more`

              - `"invalid_tool_input"`

              - `"unavailable"`

              - `"too_many_requests"`

              - `"execution_time_exceeded"`

              - `"file_not_found"`

            - `error_message: string or null`

          - `BetaTextEditorCodeExecutionViewResultBlock object`

            - `type: "text_editor_code_execution_view_result"`

              default: text_editor_code_execution_view_result

            - `content: string`

            - `file_type: "text" or "image" or "pdf"`

              - `"text"`

              - `"image"`

              - `"pdf"`

            - `num_lines: number or null`

            - `start_line: number or null`

            - `total_lines: number or null`

          - `BetaTextEditorCodeExecutionCreateResultBlock object`

            - `type: "text_editor_code_execution_create_result"`

              default: text_editor_code_execution_create_result

            - `is_file_update: boolean`

          - `BetaTextEditorCodeExecutionStrReplaceResultBlock object`

            - `type: "text_editor_code_execution_str_replace_result"`

              default: text_editor_code_execution_str_replace_result

            - `lines: array of string or null`

            - `new_lines: number or null`

            - `new_start: number or null`

            - `old_lines: number or null`

            - `old_start: number or null`

        - `tool_use_id: string`

          pattern: ^srvtoolu_[a-zA-Z0-9_]+$

      - `BetaToolSearchToolResultBlock object`

        - `type: "tool_search_tool_result"`

          default: tool_search_tool_result

        - `content: BetaToolSearchToolResultErrorObject or BetaToolSearchToolSearchResultBlock`

          - `BetaToolSearchToolResultErrorObject object`

            - `type: "tool_search_tool_result_error"`

              default: tool_search_tool_result_error

            - `error_code: "invalid_tool_input" or "unavailable" or "too_many_requests" or "execution_time_exceeded"`

              - `"invalid_tool_input"`

              - `"unavailable"`

              - `"too_many_requests"`

              - `"execution_time_exceeded"`

            - `error_message: string or null`

          - `BetaToolSearchToolSearchResultBlock object`

            - `type: "tool_search_tool_search_result"`

              default: tool_search_tool_search_result

            - `tool_references: array of BetaToolReferenceBlock`

              - `type: "tool_reference"`

                default: tool_reference

              - `tool_name: string`

                minLength: 1, maxLength: 256, pattern: ^[a-zA-Z0-9_-]{1,256}$

        - `tool_use_id: string`

          pattern: ^srvtoolu_[a-zA-Z0-9_]+$

      - `BetaMCPToolUseBlock object`

        - `type: "mcp_tool_use"`

          default: mcp_tool_use

        - `id: string`

          pattern: ^[a-zA-Z0-9_-]+$

        - `input: map[unknown]`

        - `name: string`

          The name of the MCP tool

        - `server_name: string`

          The name of the MCP server

      - `BetaMCPToolResultBlock object`

        - `type: "mcp_tool_result"`

          default: mcp_tool_result

        - `content: string or array of BetaMCPToolResultContent`

          - `string`

          - `BetaMCPToolResultBlockContent = array of BetaMCPToolResultContent`

            - `BetaTextBlock object`

            - `BetaMCPToolResultImageBlock object`

              An image that an MCP tool returned. A `text` block takes the place of an image that is left out.

              - `type: "image"`

                default: image

              - `source: BetaBase64ImageSource`

                The image's media type and base64 data.

                - `BetaBase64ImageSource object`

                  - `type: "base64"`

                  - `data: string`

                    format: byte

                  - `media_type: "image/jpeg" or "image/png" or "image/gif" or "image/webp"`

                    - `"image/jpeg"`

                    - `"image/png"`

                    - `"image/gif"`

                    - `"image/webp"`

        - `is_error: boolean`

          default: false

        - `tool_use_id: string`

          pattern: ^[a-zA-Z0-9_-]+$

      - `BetaContainerUploadBlock object`

        Response model for a file uploaded to the container.

        - `type: "container_upload"`

          default: container_upload

        - `file_id: string`

      - `BetaCompactionBlock object`

        A summary that stands in for the messages it summarizes.

        A block that carries a `signature` (the compact-2026-09-04 beta) never has
        null content. A block without a `signature` has null content when no
        summary was produced. A block with null content can be sent back as
        returned, and the server ignores it.

        - `type: "compaction"`

          default: compaction

        - `content: string or null`

          The summary text, or null when no summary was produced. Never null on a block that carries a `signature`.

        - `encrypted_content: string or null`

          Opaque metadata from prior compaction, to be round-tripped verbatim

        - `signature: optional string or null`

          Signature over the summary, to be sent back with the block verbatim

        - `tool_changes: optional array of BetaResponseToolAdditionBlock or BetaResponseToolRemovalBlock or null`

          Under compact-2026-09-04, the `tool_addition` and `tool_removal` blocks that take the request's `tools` to the tool set in effect when the summarized messages end. Absent, never `[]`, when those messages held no tool block or the server did not record the changes. The request's `tools` then apply after the summary, and a caller that still needs the changes sends them itself in a `role: "system"` message after the block. Send the block back unchanged. `null` and `[]` sent back mean absent.

          - `BetaResponseToolAdditionBlock object`

            An entry of a `compaction` block's `tool_changes`: a tool the
            compacted range made available, as a reference to a `tools` entry or
            MCP toolset, or as the tool definition in effect at the end of the
            range, by value. Send it back unchanged.

            - `type: "tool_addition"`

              default: tool_addition

            - `tool: BetaResponseToolChangeToolReference or BetaResponseToolChangeMCPToolReference or BetaResponseToolChangeMCPToolsetReference or BetaToolChangeToolDefinition`

              The tool made available: a reference to a `tools` entry or MCP toolset, or a `tool_definition` carrying the definition by value.

              - `BetaResponseToolChangeToolReference object`

                Reference to a single tool, by the name the model uses to call it, as
                a `compaction` block's `tool_changes` entry reports it: a tool
                declared in `tools` or defined by an earlier `tool_addition` block.
                Send it back unchanged with the block.

                - `type: "tool_reference"`

                  default: tool_reference

                - `name: string`

              - `BetaResponseToolChangeMCPToolReference object`

                Reference to a single MCP tool, by its server and its name on that
                server, as a `compaction` block's `tool_changes` entry reports it.
                Send it back unchanged with the block.

                - `type: "mcp_tool_reference"`

                  default: mcp_tool_reference

                - `name: string`

                - `server_name: string`

              - `BetaResponseToolChangeMCPToolsetReference object`

                Reference to every tool in the named MCP server's toolset, as a
                `compaction` block's `tool_changes` entry reports it. Send it back
                unchanged with the block.

                - `type: "mcp_toolset_reference"`

                  default: mcp_toolset_reference

                - `server_name: string`

              - `BetaToolChangeToolDefinition object`

                A tool defined by value, as a `compaction` block's `tool_changes` entry
                reports it: `definition` is the tool's definition as it was sent, in the
                form of a `tools` entry, without `cache_control`. Send it back unchanged
                with the block.

                - `type: "tool_definition"`

                  default: tool_definition

                - `definition: BetaResponseToolUnion`

                  - `BetaResponseTool object`

                    A custom tool definition, as sent.

                    - `type: optional "custom" or null`

                    - `input_schema: BetaResponseToolInputSchema`

                      [JSON schema](https://json-schema.org/draft/2020-12) for this tool's input.

                      This defines the shape of the `input` that your tool accepts and that the model will produce.

                      - `type: "object"`

                      - `properties: optional map[unknown] or null`

                      - `required: optional array of string or null`

                    - `name: string`

                      Name of the tool.

                      This is how the tool will be called by the model and in `tool_use` blocks.

                      minLength: 1, maxLength: 128, pattern: ^[a-zA-Z0-9_-]{1,128}$

                    - `allowed_callers: optional array of "direct" or "code_execution_20250825" or "code_execution_20260120" or "code_execution_20260521"`

                      - `"direct"`

                      - `"code_execution_20250825"`

                      - `"code_execution_20260120"`

                      - `"code_execution_20260521"`

                    - `defer_loading: optional boolean`

                      If true, tool will not be included in initial system prompt. Only loaded when returned via tool_reference from tool search.

                    - `description: optional string`

                      Description of what this tool does.

                      Tool descriptions should be as detailed as possible. The more information that the model has about what the tool is and how to use it, the better it will perform. You can use natural language descriptions to reinforce important aspects of the tool input JSON schema.

                    - `eager_input_streaming: optional boolean or null`

                      Enable eager input streaming for this tool. When true, tool input parameters will be streamed incrementally as they are generated, and types will be inferred on-the-fly rather than buffering the full JSON output. When false, streaming is disabled for this tool even if the fine-grained-tool-streaming beta is active. When null (default), uses the default behavior based on beta headers.

                    - `input_examples: optional array of map[unknown]`

                    - `strict: optional boolean`

                      When true, guarantees schema validation on tool names and inputs

                  - `BetaToolBash20241022 object`

                    - `type: "bash_20241022"`

                    - `name: "bash"`

                      Name of the tool.

                      This is how the tool will be called by the model and in `tool_use` blocks.

                    - `allowed_callers: optional array of "direct" or "code_execution_20250825" or "code_execution_20260120" or "code_execution_20260521"`

                      - `"direct"`

                      - `"code_execution_20250825"`

                      - `"code_execution_20260120"`

                      - `"code_execution_20260521"`

                    - `cache_control: optional BetaCacheControlEphemeral or null`

                      Create a cache control breakpoint at this content block.

                      - `type: "ephemeral"`

                      - `ttl: optional "5m" or "1h"`

                        The time-to-live for the cache control breakpoint.

                        This may be one the following values:

                        - `5m`: 5 minutes
                        - `1h`: 1 hour

                        Defaults to `5m`. See [prompt caching pricing](https://platform.claude.com/docs/en/build-with-claude/prompt-caching?sdk=http) for details.

                        - `"5m"`

                        - `"1h"`

                    - `defer_loading: optional boolean`

                      If true, tool will not be included in initial system prompt. Only loaded when returned via tool_reference from tool search.

                    - `input_examples: optional array of map[unknown]`

                    - `strict: optional boolean`

                      When true, guarantees schema validation on tool names and inputs

                  - `BetaToolBash20250124 object`

                    - `type: "bash_20250124"`

                    - `name: "bash"`

                      Name of the tool.

                      This is how the tool will be called by the model and in `tool_use` blocks.

                    - `allowed_callers: optional array of "direct" or "code_execution_20250825" or "code_execution_20260120" or "code_execution_20260521"`

                      - `"direct"`

                      - `"code_execution_20250825"`

                      - `"code_execution_20260120"`

                      - `"code_execution_20260521"`

                    - `cache_control: optional BetaCacheControlEphemeral or null`

                      Create a cache control breakpoint at this content block.

                    - `defer_loading: optional boolean`

                      If true, tool will not be included in initial system prompt. Only loaded when returned via tool_reference from tool search.

                    - `input_examples: optional array of map[unknown]`

                    - `strict: optional boolean`

                      When true, guarantees schema validation on tool names and inputs

                  - `BetaCodeExecutionTool20250522 object`

                    - `type: "code_execution_20250522"`

                    - `name: "code_execution"`

                      Name of the tool.

                      This is how the tool will be called by the model and in `tool_use` blocks.

                    - `allowed_callers: optional array of "direct" or "code_execution_20250825" or "code_execution_20260120" or "code_execution_20260521"`

                      - `"direct"`

                      - `"code_execution_20250825"`

                      - `"code_execution_20260120"`

                      - `"code_execution_20260521"`

                    - `cache_control: optional BetaCacheControlEphemeral or null`

                      Create a cache control breakpoint at this content block.

                    - `defer_loading: optional boolean`

                      If true, tool will not be included in initial system prompt. Only loaded when returned via tool_reference from tool search.

                    - `strict: optional boolean`

                      When true, guarantees schema validation on tool names and inputs

                  - `BetaCodeExecutionTool20250825 object`

                    - `type: "code_execution_20250825"`

                    - `name: "code_execution"`

                      Name of the tool.

                      This is how the tool will be called by the model and in `tool_use` blocks.

                    - `allowed_callers: optional array of "direct" or "code_execution_20250825" or "code_execution_20260120" or "code_execution_20260521"`

                      - `"direct"`

                      - `"code_execution_20250825"`

                      - `"code_execution_20260120"`

                      - `"code_execution_20260521"`

                    - `cache_control: optional BetaCacheControlEphemeral or null`

                      Create a cache control breakpoint at this content block.

                    - `defer_loading: optional boolean`

                      If true, tool will not be included in initial system prompt. Only loaded when returned via tool_reference from tool search.

                    - `strict: optional boolean`

                      When true, guarantees schema validation on tool names and inputs

                  - `BetaCodeExecutionTool20260120 object`

                    A `tools` entry for the code execution tool, version `code_execution_20260120`. It adds REPL state persistence to version `code_execution_20250825`.

                    REPL state persistence applies with programmatic tool calling. With it, the Python interpreter state, such as variable bindings, persists across requests that reuse the container.

                    See the [code execution tool guide](https://platform.claude.com/docs/en/agents-and-tools/tool-use/code-execution-tool?sdk=http#tool-versions) to learn what each tool version adds.

                    - `type: "code_execution_20260120"`

                    - `name: "code_execution"`

                      Name of the tool.

                      This is how the tool will be called by the model and in `tool_use` blocks.

                    - `allowed_callers: optional array of "direct" or "code_execution_20250825" or "code_execution_20260120" or "code_execution_20260521"`

                      - `"direct"`

                      - `"code_execution_20250825"`

                      - `"code_execution_20260120"`

                      - `"code_execution_20260521"`

                    - `cache_control: optional BetaCacheControlEphemeral or null`

                      Create a cache control breakpoint at this content block.

                    - `defer_loading: optional boolean`

                      If true, tool will not be included in initial system prompt. Only loaded when returned via tool_reference from tool search.

                    - `strict: optional boolean`

                      When true, guarantees schema validation on tool names and inputs

                  - `BetaCodeExecutionTool20260521 object`

                    Code execution tool with REPL state persistence.

                    - `type: "code_execution_20260521"`

                    - `name: "code_execution"`

                      Name of the tool.

                      This is how the tool will be called by the model and in `tool_use` blocks.

                    - `allowed_callers: optional array of "direct" or "code_execution_20250825" or "code_execution_20260120" or "code_execution_20260521"`

                      - `"direct"`

                      - `"code_execution_20250825"`

                      - `"code_execution_20260120"`

                      - `"code_execution_20260521"`

                    - `cache_control: optional BetaCacheControlEphemeral or null`

                      Create a cache control breakpoint at this content block.

                    - `defer_loading: optional boolean`

                      If true, tool will not be included in initial system prompt. Only loaded when returned via tool_reference from tool search.

                    - `strict: optional boolean`

                      When true, guarantees schema validation on tool names and inputs

                  - `BetaBrowserToolset20260801 object`

                    The browser toolset: a single `tools[]` entry (carrying no
                    `name`) that declares the browser tool family. The model is served
                    the family's tool with any members disabled via `configs` removed
                    from its schema.

                    - `type: "browser_toolset_20260801"`

                    - `cache_control: optional BetaCacheControlEphemeral or null`

                      Create a cache control breakpoint at this content block.

                    - `configs: optional BetaBrowserToolsetConfigs or null`

                      Sparse per-member overrides, keyed by member name. Absent, null, and {} are equivalent; a member's defaults apply wherever its key is absent.

                      - `type: optional BetaBrowserTypeConfig or null`

                        `type`'s config overrides.

                        - `defer_loading: optional boolean or null`

                          Defer loading for this member. Must resolve to the same value on every enabled member of the toolset.

                        - `enabled: optional boolean or null`

                          Whether this member is offered to the model. Default is per member, per the toolset's documentation. A member whose enabled resolves false is withheld from the served schema.

                      - `close_tab: optional BetaBrowserCloseTabConfig or null`

                        `close_tab`'s config overrides.

                        - `defer_loading: optional boolean or null`

                          Defer loading for this member. Must resolve to the same value on every enabled member of the toolset.

                        - `enabled: optional boolean or null`

                          Whether this member is offered to the model. Default is per member, per the toolset's documentation. A member whose enabled resolves false is withheld from the served schema.

                      - `double_click: optional BetaBrowserDoubleClickConfig or null`

                        `double_click`'s config overrides.

                        - `defer_loading: optional boolean or null`

                          Defer loading for this member. Must resolve to the same value on every enabled member of the toolset.

                        - `enabled: optional boolean or null`

                          Whether this member is offered to the model. Default is per member, per the toolset's documentation. A member whose enabled resolves false is withheld from the served schema.

                      - `file_upload: optional BetaBrowserFileUploadConfig or null`

                        `file_upload`'s config overrides.

                        - `defer_loading: optional boolean or null`

                          Defer loading for this member. Must resolve to the same value on every enabled member of the toolset.

                        - `enabled: optional boolean or null`

                          Whether this member is offered to the model. Default is per member, per the toolset's documentation. A member whose enabled resolves false is withheld from the served schema.

                      - `find: optional BetaBrowserFindConfig or null`

                        `find`'s config overrides.

                        - `defer_loading: optional boolean or null`

                          Defer loading for this member. Must resolve to the same value on every enabled member of the toolset.

                        - `enabled: optional boolean or null`

                          Whether this member is offered to the model. Default is per member, per the toolset's documentation. A member whose enabled resolves false is withheld from the served schema.

                      - `form_input: optional BetaBrowserFormInputConfig or null`

                        `form_input`'s config overrides.

                        - `defer_loading: optional boolean or null`

                          Defer loading for this member. Must resolve to the same value on every enabled member of the toolset.

                        - `enabled: optional boolean or null`

                          Whether this member is offered to the model. Default is per member, per the toolset's documentation. A member whose enabled resolves false is withheld from the served schema.

                      - `get_page_text: optional BetaBrowserGetPageTextConfig or null`

                        `get_page_text`'s config overrides.

                        - `defer_loading: optional boolean or null`

                          Defer loading for this member. Must resolve to the same value on every enabled member of the toolset.

                        - `enabled: optional boolean or null`

                          Whether this member is offered to the model. Default is per member, per the toolset's documentation. A member whose enabled resolves false is withheld from the served schema.

                      - `hold_key: optional BetaBrowserHoldKeyConfig or null`

                        `hold_key`'s config overrides.

                        - `defer_loading: optional boolean or null`

                          Defer loading for this member. Must resolve to the same value on every enabled member of the toolset.

                        - `enabled: optional boolean or null`

                          Whether this member is offered to the model. Default is per member, per the toolset's documentation. A member whose enabled resolves false is withheld from the served schema.

                      - `hover: optional BetaBrowserHoverConfig or null`

                        `hover`'s config overrides.

                        - `defer_loading: optional boolean or null`

                          Defer loading for this member. Must resolve to the same value on every enabled member of the toolset.

                        - `enabled: optional boolean or null`

                          Whether this member is offered to the model. Default is per member, per the toolset's documentation. A member whose enabled resolves false is withheld from the served schema.

                      - `javascript_exec: optional BetaBrowserJavaScriptExecConfig or null`

                        `javascript_exec`'s config overrides.

                        - `defer_loading: optional boolean or null`

                          Defer loading for this member. Must resolve to the same value on every enabled member of the toolset.

                        - `enabled: optional boolean or null`

                          Whether this member is offered to the model. Default is per member, per the toolset's documentation. A member whose enabled resolves false is withheld from the served schema.

                      - `key: optional BetaBrowserKeyConfig or null`

                        `key`'s config overrides.

                        - `defer_loading: optional boolean or null`

                          Defer loading for this member. Must resolve to the same value on every enabled member of the toolset.

                        - `enabled: optional boolean or null`

                          Whether this member is offered to the model. Default is per member, per the toolset's documentation. A member whose enabled resolves false is withheld from the served schema.

                      - `left_click: optional BetaBrowserLeftClickConfig or null`

                        `left_click`'s config overrides.

                        - `defer_loading: optional boolean or null`

                          Defer loading for this member. Must resolve to the same value on every enabled member of the toolset.

                        - `enabled: optional boolean or null`

                          Whether this member is offered to the model. Default is per member, per the toolset's documentation. A member whose enabled resolves false is withheld from the served schema.

                      - `left_click_drag: optional BetaBrowserLeftClickDragConfig or null`

                        `left_click_drag`'s config overrides.

                        - `defer_loading: optional boolean or null`

                          Defer loading for this member. Must resolve to the same value on every enabled member of the toolset.

                        - `enabled: optional boolean or null`

                          Whether this member is offered to the model. Default is per member, per the toolset's documentation. A member whose enabled resolves false is withheld from the served schema.

                      - `left_mouse_down: optional BetaBrowserLeftMouseDownConfig or null`

                        `left_mouse_down`'s config overrides.

                        - `defer_loading: optional boolean or null`

                          Defer loading for this member. Must resolve to the same value on every enabled member of the toolset.

                        - `enabled: optional boolean or null`

                          Whether this member is offered to the model. Default is per member, per the toolset's documentation. A member whose enabled resolves false is withheld from the served schema.

                      - `left_mouse_up: optional BetaBrowserLeftMouseUpConfig or null`

                        `left_mouse_up`'s config overrides.

                        - `defer_loading: optional boolean or null`

                          Defer loading for this member. Must resolve to the same value on every enabled member of the toolset.

                        - `enabled: optional boolean or null`

                          Whether this member is offered to the model. Default is per member, per the toolset's documentation. A member whose enabled resolves false is withheld from the served schema.

                      - `list_tabs: optional BetaBrowserListTabsConfig or null`

                        `list_tabs`'s config overrides.

                        - `defer_loading: optional boolean or null`

                          Defer loading for this member. Must resolve to the same value on every enabled member of the toolset.

                        - `enabled: optional boolean or null`

                          Whether this member is offered to the model. Default is per member, per the toolset's documentation. A member whose enabled resolves false is withheld from the served schema.

                      - `middle_click: optional BetaBrowserMiddleClickConfig or null`

                        `middle_click`'s config overrides.

                        - `defer_loading: optional boolean or null`

                          Defer loading for this member. Must resolve to the same value on every enabled member of the toolset.

                        - `enabled: optional boolean or null`

                          Whether this member is offered to the model. Default is per member, per the toolset's documentation. A member whose enabled resolves false is withheld from the served schema.

                      - `mouse_move: optional BetaBrowserMouseMoveConfig or null`

                        `mouse_move`'s config overrides.

                        - `defer_loading: optional boolean or null`

                          Defer loading for this member. Must resolve to the same value on every enabled member of the toolset.

                        - `enabled: optional boolean or null`

                          Whether this member is offered to the model. Default is per member, per the toolset's documentation. A member whose enabled resolves false is withheld from the served schema.

                      - `navigate: optional BetaBrowserNavigateConfig or null`

                        `navigate`'s config overrides.

                        - `defer_loading: optional boolean or null`

                          Defer loading for this member. Must resolve to the same value on every enabled member of the toolset.

                        - `enabled: optional boolean or null`

                          Whether this member is offered to the model. Default is per member, per the toolset's documentation. A member whose enabled resolves false is withheld from the served schema.

                      - `new_tab: optional BetaBrowserNewTabConfig or null`

                        `new_tab`'s config overrides.

                        - `defer_loading: optional boolean or null`

                          Defer loading for this member. Must resolve to the same value on every enabled member of the toolset.

                        - `enabled: optional boolean or null`

                          Whether this member is offered to the model. Default is per member, per the toolset's documentation. A member whose enabled resolves false is withheld from the served schema.

                      - `read_console: optional BetaBrowserReadConsoleConfig or null`

                        `read_console`'s config overrides.

                        - `defer_loading: optional boolean or null`

                          Defer loading for this member. Must resolve to the same value on every enabled member of the toolset.

                        - `enabled: optional boolean or null`

                          Whether this member is offered to the model. Default is per member, per the toolset's documentation. A member whose enabled resolves false is withheld from the served schema.

                      - `read_network: optional BetaBrowserReadNetworkConfig or null`

                        `read_network`'s config overrides.

                        - `defer_loading: optional boolean or null`

                          Defer loading for this member. Must resolve to the same value on every enabled member of the toolset.

                        - `enabled: optional boolean or null`

                          Whether this member is offered to the model. Default is per member, per the toolset's documentation. A member whose enabled resolves false is withheld from the served schema.

                      - `read_page: optional BetaBrowserReadPageConfig or null`

                        `read_page`'s config overrides.

                        - `defer_loading: optional boolean or null`

                          Defer loading for this member. Must resolve to the same value on every enabled member of the toolset.

                        - `enabled: optional boolean or null`

                          Whether this member is offered to the model. Default is per member, per the toolset's documentation. A member whose enabled resolves false is withheld from the served schema.

                      - `right_click: optional BetaBrowserRightClickConfig or null`

                        `right_click`'s config overrides.

                        - `defer_loading: optional boolean or null`

                          Defer loading for this member. Must resolve to the same value on every enabled member of the toolset.

                        - `enabled: optional boolean or null`

                          Whether this member is offered to the model. Default is per member, per the toolset's documentation. A member whose enabled resolves false is withheld from the served schema.

                      - `screenshot: optional BetaBrowserScreenshotConfig or null`

                        `screenshot`'s config overrides.

                        - `defer_loading: optional boolean or null`

                          Defer loading for this member. Must resolve to the same value on every enabled member of the toolset.

                        - `enabled: optional boolean or null`

                          Whether this member is offered to the model. Default is per member, per the toolset's documentation. A member whose enabled resolves false is withheld from the served schema.

                      - `scroll: optional BetaBrowserScrollConfig or null`

                        `scroll`'s config overrides.

                        - `defer_loading: optional boolean or null`

                          Defer loading for this member. Must resolve to the same value on every enabled member of the toolset.

                        - `enabled: optional boolean or null`

                          Whether this member is offered to the model. Default is per member, per the toolset's documentation. A member whose enabled resolves false is withheld from the served schema.

                      - `scroll_to: optional BetaBrowserScrollToConfig or null`

                        `scroll_to`'s config overrides.

                        - `defer_loading: optional boolean or null`

                          Defer loading for this member. Must resolve to the same value on every enabled member of the toolset.

                        - `enabled: optional boolean or null`

                          Whether this member is offered to the model. Default is per member, per the toolset's documentation. A member whose enabled resolves false is withheld from the served schema.

                      - `switch_tab: optional BetaBrowserSwitchTabConfig or null`

                        `switch_tab`'s config overrides.

                        - `defer_loading: optional boolean or null`

                          Defer loading for this member. Must resolve to the same value on every enabled member of the toolset.

                        - `enabled: optional boolean or null`

                          Whether this member is offered to the model. Default is per member, per the toolset's documentation. A member whose enabled resolves false is withheld from the served schema.

                      - `triple_click: optional BetaBrowserTripleClickConfig or null`

                        `triple_click`'s config overrides.

                        - `defer_loading: optional boolean or null`

                          Defer loading for this member. Must resolve to the same value on every enabled member of the toolset.

                        - `enabled: optional boolean or null`

                          Whether this member is offered to the model. Default is per member, per the toolset's documentation. A member whose enabled resolves false is withheld from the served schema.

                      - `wait: optional BetaBrowserWaitConfig or null`

                        `wait`'s config overrides.

                        - `defer_loading: optional boolean or null`

                          Defer loading for this member. Must resolve to the same value on every enabled member of the toolset.

                        - `enabled: optional boolean or null`

                          Whether this member is offered to the model. Default is per member, per the toolset's documentation. A member whose enabled resolves false is withheld from the served schema.

                      - `zoom: optional BetaBrowserZoomConfig or null`

                        `zoom`'s config overrides.

                        - `defer_loading: optional boolean or null`

                          Defer loading for this member. Must resolve to the same value on every enabled member of the toolset.

                        - `enabled: optional boolean or null`

                          Whether this member is offered to the model. Default is per member, per the toolset's documentation. A member whose enabled resolves false is withheld from the served schema.

                  - `BetaToolComputerUse20241022 object`

                    - `type: "computer_20241022"`

                    - `display_height_px: number`

                      The height of the display in pixels.

                      minimum: 1

                    - `display_width_px: number`

                      The width of the display in pixels.

                      minimum: 1

                    - `name: "computer"`

                      Name of the tool.

                      This is how the tool will be called by the model and in `tool_use` blocks.

                    - `allowed_callers: optional array of "direct" or "code_execution_20250825" or "code_execution_20260120" or "code_execution_20260521"`

                      - `"direct"`

                      - `"code_execution_20250825"`

                      - `"code_execution_20260120"`

                      - `"code_execution_20260521"`

                    - `cache_control: optional BetaCacheControlEphemeral or null`

                      Create a cache control breakpoint at this content block.

                    - `defer_loading: optional boolean`

                      If true, tool will not be included in initial system prompt. Only loaded when returned via tool_reference from tool search.

                    - `display_number: optional number or null`

                      The X11 display number (e.g. 0, 1) for the display.

                      minimum: 0

                    - `input_examples: optional array of map[unknown]`

                    - `strict: optional boolean`

                      When true, guarantees schema validation on tool names and inputs

                  - `BetaMemoryTool20250818 object`

                    - `type: "memory_20250818"`

                    - `name: "memory"`

                      Name of the tool.

                      This is how the tool will be called by the model and in `tool_use` blocks.

                    - `allowed_callers: optional array of "direct" or "code_execution_20250825" or "code_execution_20260120" or "code_execution_20260521"`

                      - `"direct"`

                      - `"code_execution_20250825"`

                      - `"code_execution_20260120"`

                      - `"code_execution_20260521"`

                    - `cache_control: optional BetaCacheControlEphemeral or null`

                      Create a cache control breakpoint at this content block.

                    - `defer_loading: optional boolean`

                      If true, tool will not be included in initial system prompt. Only loaded when returned via tool_reference from tool search.

                    - `input_examples: optional array of map[unknown]`

                    - `strict: optional boolean`

                      When true, guarantees schema validation on tool names and inputs

                  - `BetaToolComputerUse20250124 object`

                    - `type: "computer_20250124"`

                    - `display_height_px: number`

                      The height of the display in pixels.

                      minimum: 1

                    - `display_width_px: number`

                      The width of the display in pixels.

                      minimum: 1

                    - `name: "computer"`

                      Name of the tool.

                      This is how the tool will be called by the model and in `tool_use` blocks.

                    - `allowed_callers: optional array of "direct" or "code_execution_20250825" or "code_execution_20260120" or "code_execution_20260521"`

                      - `"direct"`

                      - `"code_execution_20250825"`

                      - `"code_execution_20260120"`

                      - `"code_execution_20260521"`

                    - `cache_control: optional BetaCacheControlEphemeral or null`

                      Create a cache control breakpoint at this content block.

                    - `defer_loading: optional boolean`

                      If true, tool will not be included in initial system prompt. Only loaded when returned via tool_reference from tool search.

                    - `display_number: optional number or null`

                      The X11 display number (e.g. 0, 1) for the display.

                      minimum: 0

                    - `input_examples: optional array of map[unknown]`

                    - `strict: optional boolean`

                      When true, guarantees schema validation on tool names and inputs

                  - `BetaToolTextEditor20241022 object`

                    - `type: "text_editor_20241022"`

                    - `name: "str_replace_editor"`

                      Name of the tool.

                      This is how the tool will be called by the model and in `tool_use` blocks.

                    - `allowed_callers: optional array of "direct" or "code_execution_20250825" or "code_execution_20260120" or "code_execution_20260521"`

                      - `"direct"`

                      - `"code_execution_20250825"`

                      - `"code_execution_20260120"`

                      - `"code_execution_20260521"`

                    - `cache_control: optional BetaCacheControlEphemeral or null`

                      Create a cache control breakpoint at this content block.

                    - `defer_loading: optional boolean`

                      If true, tool will not be included in initial system prompt. Only loaded when returned via tool_reference from tool search.

                    - `input_examples: optional array of map[unknown]`

                    - `strict: optional boolean`

                      When true, guarantees schema validation on tool names and inputs

                  - `BetaToolComputerUse20251124 object`

                    - `type: "computer_20251124"`

                    - `display_height_px: number`

                      The height of the display in pixels.

                      minimum: 1

                    - `display_width_px: number`

                      The width of the display in pixels.

                      minimum: 1

                    - `name: "computer"`

                      Name of the tool.

                      This is how the tool will be called by the model and in `tool_use` blocks.

                    - `allowed_callers: optional array of "direct" or "code_execution_20250825" or "code_execution_20260120" or "code_execution_20260521"`

                      - `"direct"`

                      - `"code_execution_20250825"`

                      - `"code_execution_20260120"`

                      - `"code_execution_20260521"`

                    - `cache_control: optional BetaCacheControlEphemeral or null`

                      Create a cache control breakpoint at this content block.

                    - `defer_loading: optional boolean`

                      If true, tool will not be included in initial system prompt. Only loaded when returned via tool_reference from tool search.

                    - `display_number: optional number or null`

                      The X11 display number (e.g. 0, 1) for the display.

                      minimum: 0

                    - `enable_zoom: optional boolean`

                      Whether to enable an action to take a zoomed-in screenshot of the screen.

                    - `input_examples: optional array of map[unknown]`

                    - `strict: optional boolean`

                      When true, guarantees schema validation on tool names and inputs

                  - `BetaComputerToolset20260801 object`

                    The computer toolset: a single `tools[]` entry (carrying no
                    `name`) that declares the computer tool family. The model is
                    served the family's tool with any members disabled via `configs`
                    removed from its schema. Every member is enabled by default, zoom
                    included. The single-tool options `display_number` and
                    `enable_zoom` are not fields of a toolset entry — it carries only
                    `type`, `configs`, and `cache_control`; zoom is controlled
                    via `configs.zoom.enabled`.

                    - `type: "computer_toolset_20260801"`

                    - `cache_control: optional BetaCacheControlEphemeral or null`

                      Create a cache control breakpoint at this content block.

                    - `configs: optional BetaComputerToolsetConfigs or null`

                      Sparse per-member overrides, keyed by member name. Absent, null, and {} are equivalent; a member's defaults apply wherever its key is absent.

                      - `type: optional BetaComputerTypeConfig or null`

                        `type`'s config overrides.

                        - `defer_loading: optional boolean or null`

                          Defer loading for this member. Must resolve to the same value on every enabled member of the toolset.

                        - `enabled: optional boolean or null`

                          Whether this member is offered to the model. Default is per member, per the toolset's documentation. A member whose enabled resolves false is withheld from the served schema.

                      - `cursor_position: optional BetaComputerCursorPositionConfig or null`

                        `cursor_position`'s config overrides.

                        - `defer_loading: optional boolean or null`

                          Defer loading for this member. Must resolve to the same value on every enabled member of the toolset.

                        - `enabled: optional boolean or null`

                          Whether this member is offered to the model. Default is per member, per the toolset's documentation. A member whose enabled resolves false is withheld from the served schema.

                      - `double_click: optional BetaComputerDoubleClickConfig or null`

                        `double_click`'s config overrides.

                        - `defer_loading: optional boolean or null`

                          Defer loading for this member. Must resolve to the same value on every enabled member of the toolset.

                        - `enabled: optional boolean or null`

                          Whether this member is offered to the model. Default is per member, per the toolset's documentation. A member whose enabled resolves false is withheld from the served schema.

                      - `hold_key: optional BetaComputerHoldKeyConfig or null`

                        `hold_key`'s config overrides.

                        - `defer_loading: optional boolean or null`

                          Defer loading for this member. Must resolve to the same value on every enabled member of the toolset.

                        - `enabled: optional boolean or null`

                          Whether this member is offered to the model. Default is per member, per the toolset's documentation. A member whose enabled resolves false is withheld from the served schema.

                      - `key: optional BetaComputerKeyConfig or null`

                        `key`'s config overrides.

                        - `defer_loading: optional boolean or null`

                          Defer loading for this member. Must resolve to the same value on every enabled member of the toolset.

                        - `enabled: optional boolean or null`

                          Whether this member is offered to the model. Default is per member, per the toolset's documentation. A member whose enabled resolves false is withheld from the served schema.

                      - `left_click: optional BetaComputerLeftClickConfig or null`

                        `left_click`'s config overrides.

                        - `defer_loading: optional boolean or null`

                          Defer loading for this member. Must resolve to the same value on every enabled member of the toolset.

                        - `enabled: optional boolean or null`

                          Whether this member is offered to the model. Default is per member, per the toolset's documentation. A member whose enabled resolves false is withheld from the served schema.

                      - `left_click_drag: optional BetaComputerLeftClickDragConfig or null`

                        `left_click_drag`'s config overrides.

                        - `defer_loading: optional boolean or null`

                          Defer loading for this member. Must resolve to the same value on every enabled member of the toolset.

                        - `enabled: optional boolean or null`

                          Whether this member is offered to the model. Default is per member, per the toolset's documentation. A member whose enabled resolves false is withheld from the served schema.

                      - `left_mouse_down: optional BetaComputerLeftMouseDownConfig or null`

                        `left_mouse_down`'s config overrides.

                        - `defer_loading: optional boolean or null`

                          Defer loading for this member. Must resolve to the same value on every enabled member of the toolset.

                        - `enabled: optional boolean or null`

                          Whether this member is offered to the model. Default is per member, per the toolset's documentation. A member whose enabled resolves false is withheld from the served schema.

                      - `left_mouse_up: optional BetaComputerLeftMouseUpConfig or null`

                        `left_mouse_up`'s config overrides.

                        - `defer_loading: optional boolean or null`

                          Defer loading for this member. Must resolve to the same value on every enabled member of the toolset.

                        - `enabled: optional boolean or null`

                          Whether this member is offered to the model. Default is per member, per the toolset's documentation. A member whose enabled resolves false is withheld from the served schema.

                      - `middle_click: optional BetaComputerMiddleClickConfig or null`

                        `middle_click`'s config overrides.

                        - `defer_loading: optional boolean or null`

                          Defer loading for this member. Must resolve to the same value on every enabled member of the toolset.

                        - `enabled: optional boolean or null`

                          Whether this member is offered to the model. Default is per member, per the toolset's documentation. A member whose enabled resolves false is withheld from the served schema.

                      - `mouse_move: optional BetaComputerMouseMoveConfig or null`

                        `mouse_move`'s config overrides.

                        - `defer_loading: optional boolean or null`

                          Defer loading for this member. Must resolve to the same value on every enabled member of the toolset.

                        - `enabled: optional boolean or null`

                          Whether this member is offered to the model. Default is per member, per the toolset's documentation. A member whose enabled resolves false is withheld from the served schema.

                      - `right_click: optional BetaComputerRightClickConfig or null`

                        `right_click`'s config overrides.

                        - `defer_loading: optional boolean or null`

                          Defer loading for this member. Must resolve to the same value on every enabled member of the toolset.

                        - `enabled: optional boolean or null`

                          Whether this member is offered to the model. Default is per member, per the toolset's documentation. A member whose enabled resolves false is withheld from the served schema.

                      - `screenshot: optional BetaComputerScreenshotConfig or null`

                        `screenshot`'s config overrides.

                        - `defer_loading: optional boolean or null`

                          Defer loading for this member. Must resolve to the same value on every enabled member of the toolset.

                        - `enabled: optional boolean or null`

                          Whether this member is offered to the model. Default is per member, per the toolset's documentation. A member whose enabled resolves false is withheld from the served schema.

                      - `scroll: optional BetaComputerScrollConfig or null`

                        `scroll`'s config overrides.

                        - `defer_loading: optional boolean or null`

                          Defer loading for this member. Must resolve to the same value on every enabled member of the toolset.

                        - `enabled: optional boolean or null`

                          Whether this member is offered to the model. Default is per member, per the toolset's documentation. A member whose enabled resolves false is withheld from the served schema.

                      - `triple_click: optional BetaComputerTripleClickConfig or null`

                        `triple_click`'s config overrides.

                        - `defer_loading: optional boolean or null`

                          Defer loading for this member. Must resolve to the same value on every enabled member of the toolset.

                        - `enabled: optional boolean or null`

                          Whether this member is offered to the model. Default is per member, per the toolset's documentation. A member whose enabled resolves false is withheld from the served schema.

                      - `wait: optional BetaComputerWaitConfig or null`

                        `wait`'s config overrides.

                        - `defer_loading: optional boolean or null`

                          Defer loading for this member. Must resolve to the same value on every enabled member of the toolset.

                        - `enabled: optional boolean or null`

                          Whether this member is offered to the model. Default is per member, per the toolset's documentation. A member whose enabled resolves false is withheld from the served schema.

                      - `zoom: optional BetaComputerZoomConfig or null`

                        `zoom`'s config overrides.

                        - `defer_loading: optional boolean or null`

                          Defer loading for this member. Must resolve to the same value on every enabled member of the toolset.

                        - `enabled: optional boolean or null`

                          Whether this member is offered to the model. Default is per member, per the toolset's documentation. A member whose enabled resolves false is withheld from the served schema.

                  - `BetaToolTextEditor20250124 object`

                    - `type: "text_editor_20250124"`

                    - `name: "str_replace_editor"`

                      Name of the tool.

                      This is how the tool will be called by the model and in `tool_use` blocks.

                    - `allowed_callers: optional array of "direct" or "code_execution_20250825" or "code_execution_20260120" or "code_execution_20260521"`

                      - `"direct"`

                      - `"code_execution_20250825"`

                      - `"code_execution_20260120"`

                      - `"code_execution_20260521"`

                    - `cache_control: optional BetaCacheControlEphemeral or null`

                      Create a cache control breakpoint at this content block.

                    - `defer_loading: optional boolean`

                      If true, tool will not be included in initial system prompt. Only loaded when returned via tool_reference from tool search.

                    - `input_examples: optional array of map[unknown]`

                    - `strict: optional boolean`

                      When true, guarantees schema validation on tool names and inputs

                  - `BetaToolTextEditor20250429 object`

                    - `type: "text_editor_20250429"`

                    - `name: "str_replace_based_edit_tool"`

                      Name of the tool.

                      This is how the tool will be called by the model and in `tool_use` blocks.

                    - `allowed_callers: optional array of "direct" or "code_execution_20250825" or "code_execution_20260120" or "code_execution_20260521"`

                      - `"direct"`

                      - `"code_execution_20250825"`

                      - `"code_execution_20260120"`

                      - `"code_execution_20260521"`

                    - `cache_control: optional BetaCacheControlEphemeral or null`

                      Create a cache control breakpoint at this content block.

                    - `defer_loading: optional boolean`

                      If true, tool will not be included in initial system prompt. Only loaded when returned via tool_reference from tool search.

                    - `input_examples: optional array of map[unknown]`

                    - `strict: optional boolean`

                      When true, guarantees schema validation on tool names and inputs

                  - `BetaToolTextEditor20250728 object`

                    - `type: "text_editor_20250728"`

                    - `name: "str_replace_based_edit_tool"`

                      Name of the tool.

                      This is how the tool will be called by the model and in `tool_use` blocks.

                    - `allowed_callers: optional array of "direct" or "code_execution_20250825" or "code_execution_20260120" or "code_execution_20260521"`

                      - `"direct"`

                      - `"code_execution_20250825"`

                      - `"code_execution_20260120"`

                      - `"code_execution_20260521"`

                    - `cache_control: optional BetaCacheControlEphemeral or null`

                      Create a cache control breakpoint at this content block.

                    - `defer_loading: optional boolean`

                      If true, tool will not be included in initial system prompt. Only loaded when returned via tool_reference from tool search.

                    - `input_examples: optional array of map[unknown]`

                    - `max_characters: optional number or null`

                      Maximum number of characters to display when viewing a file. If not specified, defaults to displaying the full file.

                      minimum: 1

                    - `strict: optional boolean`

                      When true, guarantees schema validation on tool names and inputs

                  - `BetaWebSearchTool20250305 object`

                    - `type: "web_search_20250305"`

                    - `name: "web_search"`

                      Name of the tool.

                      This is how the tool will be called by the model and in `tool_use` blocks.

                    - `allowed_callers: optional array of "direct" or "code_execution_20250825" or "code_execution_20260120" or "code_execution_20260521"`

                      - `"direct"`

                      - `"code_execution_20250825"`

                      - `"code_execution_20260120"`

                      - `"code_execution_20260521"`

                    - `allowed_domains: optional array of string or null`

                      If provided, only these domains will be included in results. Cannot be used alongside `blocked_domains`.

                    - `blocked_domains: optional array of string or null`

                      If provided, these domains will never appear in results. Cannot be used alongside `allowed_domains`.

                    - `cache_control: optional BetaCacheControlEphemeral or null`

                      Create a cache control breakpoint at this content block.

                    - `defer_loading: optional boolean`

                      If true, tool will not be included in initial system prompt. Only loaded when returned via tool_reference from tool search.

                    - `max_uses: optional number or null`

                      Maximum number of times the tool can be used in the API request.

                      minimum: 1

                    - `strict: optional boolean`

                      When true, guarantees schema validation on tool names and inputs

                    - `user_location: optional BetaUserLocation or null`

                      Parameters for the user's location. Used to provide more relevant search results.

                      - `type: "approximate"`

                      - `city: optional string or null`

                        The city of the user.

                        minLength: 1, maxLength: 255

                      - `country: optional string or null`

                        The two letter [ISO country code](https://en.wikipedia.org/wiki/ISO_3166-1_alpha-2) of the user.

                        minLength: 2, maxLength: 2

                      - `region: optional string or null`

                        The region of the user.

                        minLength: 1, maxLength: 255

                      - `timezone: optional string or null`

                        The [IANA timezone](https://nodatime.org/TimeZones) of the user.

                        minLength: 1, maxLength: 255

                  - `BetaWebFetchTool20250910 object`

                    - `type: "web_fetch_20250910"`

                    - `name: "web_fetch"`

                      Name of the tool.

                      This is how the tool will be called by the model and in `tool_use` blocks.

                    - `allowed_callers: optional array of "direct" or "code_execution_20250825" or "code_execution_20260120" or "code_execution_20260521"`

                      - `"direct"`

                      - `"code_execution_20250825"`

                      - `"code_execution_20260120"`

                      - `"code_execution_20260521"`

                    - `allowed_domains: optional array of string or null`

                      List of domains to allow fetching from

                    - `blocked_domains: optional array of string or null`

                      List of domains to block fetching from

                    - `cache_control: optional BetaCacheControlEphemeral or null`

                      Create a cache control breakpoint at this content block.

                    - `citations: optional BetaCitationsConfigParam or null`

                      Citations configuration for fetched documents. Citations are disabled by default.

                      - `enabled: optional boolean`

                    - `defer_loading: optional boolean`

                      If true, tool will not be included in initial system prompt. Only loaded when returned via tool_reference from tool search.

                    - `max_content_tokens: optional number or null`

                      Maximum number of tokens used by including web page text content in the context. The limit is approximate and does not apply to binary content such as PDFs.

                      minimum: 1

                    - `max_uses: optional number or null`

                      Maximum number of times the tool can be used in the API request.

                      minimum: 1

                    - `strict: optional boolean`

                      When true, guarantees schema validation on tool names and inputs

                    - `url_sources: optional BetaWebFetchURLSources or null`

                      Which sources contribute to the set of URLs the tool may fetch. Omitted means every source.

                      - `client_tool_results: optional BetaWebFetchURLSourceAll or BetaWebFetchURLSourceNone or BetaWebFetchURLSourceOnly or BetaWebFetchURLSourceExcept`

                        Which client tools' results contribute fetchable URLs: "all", "none", or an only or except list of client tool names from tools[].

                        - `BetaWebFetchURLSourceAll object`

                          The `url_sources` variant under which a source contributes in
                          full: every result of the tool filter's source, or all user input.

                          - `type: "all"`

                        - `BetaWebFetchURLSourceNone object`

                          The `url_sources` variant under which a source contributes nothing:
                          no result of the tool filter's source, or no user input.

                          - `type: "none"`

                        - `BetaWebFetchURLSourceOnly object`

                          The tool filter variant under which only the named tools' results
                          contribute.

                          - `type: "only"`

                          - `tools: array of BetaWebFetchURLSourceToolReference`

                            - `type: "tool_reference"`

                            - `name: string`

                        - `BetaWebFetchURLSourceExcept object`

                          The tool filter variant under which every result but the named
                          tools' contributes.

                          - `type: "except"`

                          - `tools: array of BetaWebFetchURLSourceToolReference`

                            - `type: "tool_reference"`

                            - `name: string`

                      - `server_tool_results: optional BetaWebFetchURLSourceAll or BetaWebFetchURLSourceNone or BetaWebFetchURLSourceOnly or BetaWebFetchURLSourceExcept`

                        Which server tools' results contribute fetchable URLs: "all", "none", or an only or except list of server tool names from tools[]; only web_search and web_fetch results ever contribute.

                        - `BetaWebFetchURLSourceAll object`

                          The `url_sources` variant under which a source contributes in
                          full: every result of the tool filter's source, or all user input.

                        - `BetaWebFetchURLSourceNone object`

                          The `url_sources` variant under which a source contributes nothing:
                          no result of the tool filter's source, or no user input.

                        - `BetaWebFetchURLSourceOnly object`

                          The tool filter variant under which only the named tools' results
                          contribute.

                        - `BetaWebFetchURLSourceExcept object`

                          The tool filter variant under which every result but the named
                          tools' contributes.

                      - `user_input: optional BetaWebFetchURLSourceAll or BetaWebFetchURLSourceNone`

                        Whether URLs in user messages are fetchable: "all" or "none".

                        - `BetaWebFetchURLSourceAll object`

                          The `url_sources` variant under which a source contributes in
                          full: every result of the tool filter's source, or all user input.

                        - `BetaWebFetchURLSourceNone object`

                          The `url_sources` variant under which a source contributes nothing:
                          no result of the tool filter's source, or no user input.

                  - `BetaWebSearchTool20260209 object`

                    - `type: "web_search_20260209"`

                    - `name: "web_search"`

                      Name of the tool.

                      This is how the tool will be called by the model and in `tool_use` blocks.

                    - `allowed_callers: optional array of "direct" or "code_execution_20250825" or "code_execution_20260120" or "code_execution_20260521"`

                      - `"direct"`

                      - `"code_execution_20250825"`

                      - `"code_execution_20260120"`

                      - `"code_execution_20260521"`

                    - `allowed_domains: optional array of string or null`

                      If provided, only these domains will be included in results. Cannot be used alongside `blocked_domains`.

                    - `blocked_domains: optional array of string or null`

                      If provided, these domains will never appear in results. Cannot be used alongside `allowed_domains`.

                    - `cache_control: optional BetaCacheControlEphemeral or null`

                      Create a cache control breakpoint at this content block.

                    - `defer_loading: optional boolean`

                      If true, tool will not be included in initial system prompt. Only loaded when returned via tool_reference from tool search.

                    - `max_uses: optional number or null`

                      Maximum number of times the tool can be used in the API request.

                      minimum: 1

                    - `strict: optional boolean`

                      When true, guarantees schema validation on tool names and inputs

                    - `user_location: optional BetaUserLocation or null`

                      Parameters for the user's location. Used to provide more relevant search results.

                  - `BetaWebFetchTool20260209 object`

                    - `type: "web_fetch_20260209"`

                    - `name: "web_fetch"`

                      Name of the tool.

                      This is how the tool will be called by the model and in `tool_use` blocks.

                    - `allowed_callers: optional array of "direct" or "code_execution_20250825" or "code_execution_20260120" or "code_execution_20260521"`

                      - `"direct"`

                      - `"code_execution_20250825"`

                      - `"code_execution_20260120"`

                      - `"code_execution_20260521"`

                    - `allowed_domains: optional array of string or null`

                      List of domains to allow fetching from

                    - `blocked_domains: optional array of string or null`

                      List of domains to block fetching from

                    - `cache_control: optional BetaCacheControlEphemeral or null`

                      Create a cache control breakpoint at this content block.

                    - `citations: optional BetaCitationsConfigParam or null`

                      Citations configuration for fetched documents. Citations are disabled by default.

                    - `defer_loading: optional boolean`

                      If true, tool will not be included in initial system prompt. Only loaded when returned via tool_reference from tool search.

                    - `max_content_tokens: optional number or null`

                      Maximum number of tokens used by including web page text content in the context. The limit is approximate and does not apply to binary content such as PDFs.

                      minimum: 1

                    - `max_uses: optional number or null`

                      Maximum number of times the tool can be used in the API request.

                      minimum: 1

                    - `strict: optional boolean`

                      When true, guarantees schema validation on tool names and inputs

                    - `url_sources: optional BetaWebFetchURLSources or null`

                      Which sources contribute to the set of URLs the tool may fetch. Omitted means every source.

                  - `BetaWebFetchTool20260309 object`

                    Web fetch tool with use_cache parameter for bypassing cached content.

                    - `type: "web_fetch_20260309"`

                    - `name: "web_fetch"`

                      Name of the tool.

                      This is how the tool will be called by the model and in `tool_use` blocks.

                    - `allowed_callers: optional array of "direct" or "code_execution_20250825" or "code_execution_20260120" or "code_execution_20260521"`

                      - `"direct"`

                      - `"code_execution_20250825"`

                      - `"code_execution_20260120"`

                      - `"code_execution_20260521"`

                    - `allowed_domains: optional array of string or null`

                      List of domains to allow fetching from

                    - `blocked_domains: optional array of string or null`

                      List of domains to block fetching from

                    - `cache_control: optional BetaCacheControlEphemeral or null`

                      Create a cache control breakpoint at this content block.

                    - `citations: optional BetaCitationsConfigParam or null`

                      Citations configuration for fetched documents. Citations are disabled by default.

                    - `defer_loading: optional boolean`

                      If true, tool will not be included in initial system prompt. Only loaded when returned via tool_reference from tool search.

                    - `max_content_tokens: optional number or null`

                      Maximum number of tokens used by including web page text content in the context. The limit is approximate and does not apply to binary content such as PDFs.

                      minimum: 1

                    - `max_uses: optional number or null`

                      Maximum number of times the tool can be used in the API request.

                      minimum: 1

                    - `strict: optional boolean`

                      When true, guarantees schema validation on tool names and inputs

                    - `url_sources: optional BetaWebFetchURLSources or null`

                      Which sources contribute to the set of URLs the tool may fetch. Omitted means every source.

                    - `use_cache: optional boolean`

                      Whether to use cached content. Set to false to bypass the cache and fetch fresh content. Only set to false when the user explicitly requests fresh content or when fetching rapidly-changing sources.

                  - `BetaWebSearchTool20260318 object`

                    - `type: "web_search_20260318"`

                    - `name: "web_search"`

                      Name of the tool.

                      This is how the tool will be called by the model and in `tool_use` blocks.

                    - `allowed_callers: optional array of "direct" or "code_execution_20250825" or "code_execution_20260120" or "code_execution_20260521"`

                      - `"direct"`

                      - `"code_execution_20250825"`

                      - `"code_execution_20260120"`

                      - `"code_execution_20260521"`

                    - `allowed_domains: optional array of string or null`

                      If provided, only these domains will be included in results. Cannot be used alongside `blocked_domains`.

                    - `blocked_domains: optional array of string or null`

                      If provided, these domains will never appear in results. Cannot be used alongside `allowed_domains`.

                    - `cache_control: optional BetaCacheControlEphemeral or null`

                      Create a cache control breakpoint at this content block.

                    - `defer_loading: optional boolean`

                      If true, tool will not be included in initial system prompt. Only loaded when returned via tool_reference from tool search.

                    - `max_uses: optional number or null`

                      Maximum number of times the tool can be used in the API request.

                      minimum: 1

                    - `response_inclusion: optional "full" or "excluded"`

                      How this tool's result blocks appear in the API response when the result was consumed by a completed code_execution call in the same turn. 'full' returns the complete content (default). 'excluded' drops the nested server_tool_use and result block pair entirely. Results from direct calls, or from code_execution calls that paused before completing, are always returned in full so they can be sent back on the next turn.

                      - `"full"`

                      - `"excluded"`

                    - `strict: optional boolean`

                      When true, guarantees schema validation on tool names and inputs

                    - `user_location: optional BetaUserLocation or null`

                      Parameters for the user's location. Used to provide more relevant search results.

                  - `BetaWebFetchTool20260318 object`

                    - `type: "web_fetch_20260318"`

                    - `name: "web_fetch"`

                      Name of the tool.

                      This is how the tool will be called by the model and in `tool_use` blocks.

                    - `allowed_callers: optional array of "direct" or "code_execution_20250825" or "code_execution_20260120" or "code_execution_20260521"`

                      - `"direct"`

                      - `"code_execution_20250825"`

                      - `"code_execution_20260120"`

                      - `"code_execution_20260521"`

                    - `allowed_domains: optional array of string or null`

                      List of domains to allow fetching from

                    - `blocked_domains: optional array of string or null`

                      List of domains to block fetching from

                    - `cache_control: optional BetaCacheControlEphemeral or null`

                      Create a cache control breakpoint at this content block.

                    - `citations: optional BetaCitationsConfigParam or null`

                      Citations configuration for fetched documents. Citations are disabled by default.

                    - `defer_loading: optional boolean`

                      If true, tool will not be included in initial system prompt. Only loaded when returned via tool_reference from tool search.

                    - `max_content_tokens: optional number or null`

                      Maximum number of tokens used by including web page text content in the context. The limit is approximate and does not apply to binary content such as PDFs.

                      minimum: 1

                    - `max_uses: optional number or null`

                      Maximum number of times the tool can be used in the API request.

                      minimum: 1

                    - `response_inclusion: optional "full" or "excluded"`

                      How this tool's result blocks appear in the API response when the result was consumed by a completed code_execution call in the same turn. 'full' returns the complete content (default). 'excluded' drops the nested server_tool_use and result block pair entirely. Results from direct calls, or from code_execution calls that paused before completing, are always returned in full so they can be sent back on the next turn.

                      - `"full"`

                      - `"excluded"`

                    - `strict: optional boolean`

                      When true, guarantees schema validation on tool names and inputs

                    - `url_sources: optional BetaWebFetchURLSources or null`

                      Which sources contribute to the set of URLs the tool may fetch. Omitted means every source.

                    - `use_cache: optional boolean`

                      Whether to use cached content. Set to false to bypass the cache and fetch fresh content. Only set to false when the user explicitly requests fresh content or when fetching rapidly-changing sources.

                  - `BetaAdvisorTool20260301 object`

                    - `type: "advisor_20260301"`

                    - `model: Model`

                      The model that will complete your prompt.

                      See [models](https://docs.anthropic.com/en/docs/models-overview) for additional details and options.

                      - `"claude-opus-5-6"`

                        Powerful intelligence for coding, knowledge work, and long-running agents

                      - `"claude-sonnet-5-6"`

                        Efficient model for coding and agents

                      - `"claude-fable-5-2"`

                        Built for the most ambitious work in coding, enterprise workflows, and the sciences

                      - `"claude-mythos-5-2"`

                        Built for the most demanding cybersecurity and life sciences research, available through verification programs

                      - `"claude-haiku-5-5"`

                        Fastest model for high-volume, real-time tasks

                      - `"claude-sonnet-5-5"`

                        Efficient model for coding and agents

                      - `"claude-fable-5-1"`

                        Frontier intelligence for ambitious tasks across coding, scientific discovery, and enterprise workflows

                      - `"claude-opus-5-5"`

                        Powerful intelligence for coding, knowledge work, and long-running agents

                      - `"claude-mythos-5-1"`

                        Our most capable model for cybersecurity and biology research, available through trusted access programs

                      - `"claude-sonnet-5"`

                        Efficient model for coding and agents

                      - `"claude-fable-5"`

                        Next generation of intelligence for the hardest knowledge work and coding problems

                      - `"claude-mythos-5"`

                        Most capable model for cybersecurity and biology research

                      - `"claude-opus-5"`

                        Powerful intelligence for long-running agents and coding

                      - `"claude-opus-4-8"`

                        Powerful intelligence for long-running agents and coding

                      - `"claude-opus-4-7"`

                        Powerful intelligence for long-running agents and coding

                      - `"claude-opus-4-6"`

                        Powerful intelligence for long-running agents and coding

                      - `"claude-sonnet-4-6"`

                        Best combination of speed and intelligence

                      - `"claude-haiku-4-5"`

                      - `"claude-haiku-4-5-20251001"`

                      - `"claude-opus-4-5"`

                        **Deprecated**: Will reach end-of-life on January 22, 2027. Please migrate to claude-opus-5-5. Visit https://docs.anthropic.com/en/docs/resources/model-deprecations for more information.

                        Powerful intelligence for long-running agents and coding

                      - `"claude-opus-4-5-20251101"`

                        **Deprecated**: Will reach end-of-life on January 22, 2027. Please migrate to claude-opus-5-5. Visit https://docs.anthropic.com/en/docs/resources/model-deprecations for more information.

                        Powerful intelligence for long-running agents and coding

                      - `string`

                    - `name: "advisor"`

                      Name of the tool.

                      This is how the tool will be called by the model and in `tool_use` blocks.

                    - `allowed_callers: optional array of "direct" or "code_execution_20250825" or "code_execution_20260120" or "code_execution_20260521"`

                      - `"direct"`

                      - `"code_execution_20250825"`

                      - `"code_execution_20260120"`

                      - `"code_execution_20260521"`

                    - `cache_control: optional BetaCacheControlEphemeral or null`

                      Create a cache control breakpoint at this content block.

                    - `caching: optional BetaCacheControlEphemeral or null`

                      Caching for the advisor's own prompt. When set, each advisor call writes a cache entry at the given TTL so subsequent calls in the same conversation read the stable prefix. When omitted, the advisor prompt is not cached.

                    - `defer_loading: optional boolean`

                      If true, tool will not be included in initial system prompt. Only loaded when returned via tool_reference from tool search.

                    - `max_tokens: optional number or null`

                      Bounds the advisor's total output (thinking + text) per call. When the advisor hits this cap, the returned advisor_result or advisor_redacted_result block carries stop_reason='max_tokens', and a truncation note is appended to the advice text the worker model sees (inside the encrypted blob in redacted mode). When set, the API also passes the advisor its remaining-token budget, so the advisor shapes its output toward the cap. When omitted, the advisor model's default output cap applies and the API doesn't pass a budget.

                      minimum: 1024

                    - `max_uses: optional number or null`

                      Maximum number of times the tool can be used in the API request.

                      minimum: 1

                    - `strict: optional boolean`

                      When true, guarantees schema validation on tool names and inputs

                  - `BetaToolSearchToolBM25_20251119 object`

                    - `type: "tool_search_tool_bm25_20251119" or "tool_search_tool_bm25"`

                      - `"tool_search_tool_bm25_20251119"`

                      - `"tool_search_tool_bm25"`

                    - `name: "tool_search_tool_bm25"`

                      Name of the tool.

                      This is how the tool will be called by the model and in `tool_use` blocks.

                    - `allowed_callers: optional array of "direct" or "code_execution_20250825" or "code_execution_20260120" or "code_execution_20260521"`

                      - `"direct"`

                      - `"code_execution_20250825"`

                      - `"code_execution_20260120"`

                      - `"code_execution_20260521"`

                    - `cache_control: optional BetaCacheControlEphemeral or null`

                      Create a cache control breakpoint at this content block.

                    - `defer_loading: optional boolean`

                      If true, tool will not be included in initial system prompt. Only loaded when returned via tool_reference from tool search.

                    - `strict: optional boolean`

                      When true, guarantees schema validation on tool names and inputs

                  - `BetaToolSearchToolRegex20251119 object`

                    - `type: "tool_search_tool_regex_20251119" or "tool_search_tool_regex"`

                      - `"tool_search_tool_regex_20251119"`

                      - `"tool_search_tool_regex"`

                    - `name: "tool_search_tool_regex"`

                      Name of the tool.

                      This is how the tool will be called by the model and in `tool_use` blocks.

                    - `allowed_callers: optional array of "direct" or "code_execution_20250825" or "code_execution_20260120" or "code_execution_20260521"`

                      - `"direct"`

                      - `"code_execution_20250825"`

                      - `"code_execution_20260120"`

                      - `"code_execution_20260521"`

                    - `cache_control: optional BetaCacheControlEphemeral or null`

                      Create a cache control breakpoint at this content block.

                    - `defer_loading: optional boolean`

                      If true, tool will not be included in initial system prompt. Only loaded when returned via tool_reference from tool search.

                    - `strict: optional boolean`

                      When true, guarantees schema validation on tool names and inputs

                  - `BetaMCPToolset object`

                    Configuration for a group of tools from an MCP server.

                    Allows configuring enabled status and defer_loading for all tools
                    from an MCP server, with optional per-tool overrides.

                    - `type: "mcp_toolset"`

                    - `mcp_server_name: string`

                      Name of the MCP server to configure tools for

                      minLength: 1, maxLength: 255

                    - `cache_control: optional BetaCacheControlEphemeral or null`

                      Create a cache control breakpoint at this content block.

                    - `configs: optional map[BetaMCPToolConfig] or null`

                      Configuration overrides for specific tools, keyed by tool name

                      - `defer_loading: optional boolean`

                      - `enabled: optional boolean`

                    - `default_config: optional BetaMCPToolDefaultConfig`

                      Default configuration applied to all tools from this server

                      - `defer_loading: optional boolean`

                      - `enabled: optional boolean`

                    - `tools: optional array of BetaMCPToolParam or null`

                      The server's tool listing, pinned: when present, the server is not asked for its tools before sampling and exactly these entries, with `default_config` and `configs` applied, are the toolset's tools. Copy it from the `mcp_tool_listing` block of an earlier response.

                      - `input_schema: map[unknown]`

                        The tool's input schema as the MCP server lists it, verbatim.

                      - `name: string`

                        The tool's name as the MCP server lists it (not prefixed with the server name).

                        minLength: 1

                      - `description: optional string or null`

                        The tool's description as the MCP server lists it.

                  - `BetaWaitTool20261101 object`

                    The tool that the model calls when it has nothing to do until a running
                    tool call has a result.

                    Declare it from the first request of a conversation, so that `tools` does not
                    change midway. A request must declare it once `messages` holds a `tool_result`
                    whose `status` is `running`, or a later result for the same call.

                    The API does not wait. After a `wait` call, send your next request when a
                    result is ready, or when any `timeout_seconds` in the `wait` call's input or
                    your `max_wait_seconds` has passed. In that request, answer the `wait` call
                    with a `tool_result` of its own, and send each ready result as a `tool_result`
                    with the `tool_use_id` of the call that it belongs to.

                    - `type: "wait_20261101"`

                    - `name: "wait"`

                      Name of the tool.

                      This is how the tool will be called by the model and in `tool_use` blocks.

                    - `cache_control: optional BetaCacheControlEphemeral or null`

                      Create a cache control breakpoint at this content block.

                    - `max_wait_seconds: optional number`

                      The longest that one wait may last, in seconds. The model is told this limit. The API does not enforce it, so your code must end the wait.

                      minimum: 1, maximum: 86400

          - `BetaResponseToolRemovalBlock object`

            An entry of a `compaction` block's `tool_changes`: a tool of the
            request's `tools` (or an MCP tool or toolset) that the compacted range
            withdrew. Send it back unchanged.

            - `type: "tool_removal"`

              default: tool_removal

            - `tool: BetaResponseToolChangeToolReference or BetaResponseToolChangeMCPToolReference or BetaResponseToolChangeMCPToolsetReference`

              A reference to the withdrawn `tools` entry, MCP tool or MCP toolset.

              - `BetaResponseToolChangeToolReference object`

                Reference to a single tool, by the name the model uses to call it, as
                a `compaction` block's `tool_changes` entry reports it: a tool
                declared in `tools` or defined by an earlier `tool_addition` block.
                Send it back unchanged with the block.

              - `BetaResponseToolChangeMCPToolReference object`

                Reference to a single MCP tool, by its server and its name on that
                server, as a `compaction` block's `tool_changes` entry reports it.
                Send it back unchanged with the block.

              - `BetaResponseToolChangeMCPToolsetReference object`

                Reference to every tool in the named MCP server's toolset, as a
                `compaction` block's `tool_changes` entry reports it. Send it back
                unchanged with the block.

      - `BetaFallbackBlock object`

        Marks the point in `content` where one model's output gives way to the next.

        One block appears per hop where a preceding model actually ran this turn and
        declined. A turn where no preceding model ran and declined has no such
        boundary and carries no block — the signal for whether a fallback model
        served the response is the presence of a `fallback_message` entry in
        `usage.iterations`, not this block.

        The block is treated like a server-tool content block for streaming: it
        arrives via the standard `content_block_start` / `content_block_stop`
        pair and carries no deltas.

        - `type: "fallback"`

          default: fallback

        - `from: BetaFallbackInfo`

          The model whose output ends at this point — the model that declined at this hop. When the declining hop is the requested model, its `model` echoes the top-level `model` string the caller sent (alias or canonical); when the declining hop is a fallback model, its `model` is that model's canonical id.

          - `model: Model`

            The model that will complete your prompt.

            See [models](https://docs.anthropic.com/en/docs/models-overview) for additional details and options.

        - `to: BetaFallbackInfo`

          The fallback model producing the content that follows this block. Its `model` is always the canonical id.

        - `trigger: BetaFallbackRefusalTrigger`

          What caused the `from` model to hand over at this hop.

          - `type: "refusal"`

            default: refusal

          - `category: "cyber" or "bio" or "frontier_llm" or 3 more or null`

            The policy category that triggered the `from` model's refusal at this hop. `null` when the refusal doesn't map to a named category. Same vocabulary as `stop_details.category`.

            - `"cyber"`

              The request could enable cyber harm, such as malware or exploit development. Benign cybersecurity work can also trigger this category.

            - `"bio"`

              The request could enable biological harm, such as dangerous lab methods. Beneficial life sciences work can also trigger this category.

            - `"frontier_llm"`

              The request may involve work that could speed up frontier AI development. Adjacent AI research work can also trigger this category.

            - `"reasoning_extraction"`

              The request asks the model to reproduce its internal reasoning in the response text. To get reasoning in a structured form instead, use [adaptive thinking](https://platform.claude.com/docs/en/build-with-claude/adaptive-thinking?sdk=http).

            - `"general_harms"`

              The request could be related to an area that was determined as harmful. Benign work might sometimes trigger this category.

            - `"cryptanalysis"`

              The request could help with research aimed at breaking widely used cryptography deployed in real-world systems, including legacy or deprecated schemes, or at solving the math problems that this cryptography relies on. Benign math and cybersecurity work can also trigger this category.

      - `BetaMCPToolListingBlock object`

        The tool listing the server fetched from an MCP server while producing
        this response. Send the assistant message back unchanged, this block
        included, so later requests use this listing instead of asking the MCP
        server again.

        - `type: "mcp_tool_listing"`

          default: mcp_tool_listing

        - `mcp_server_name: string`

        - `tools: array of BetaMCPTool`

          - `input_schema: map[unknown]`

          - `name: string`

          - `description: optional string`

    - `context_management: BetaContextManagementResponse or null`

      Context management response.

      Information about context management strategies applied during the request.

      - `applied_edits: array of BetaClearToolUses20250919EditResponse or BetaClearThinking20251015EditResponse`

        List of context management edits that were applied.

        - `BetaClearToolUses20250919EditResponse object`

          - `type: "clear_tool_uses_20250919"`

            The type of context management edit applied.

            default: clear_tool_uses_20250919

          - `cleared_input_tokens: number`

            Number of input tokens cleared by this edit.

            minimum: 0

          - `cleared_tool_uses: number`

            Number of tool uses that were cleared.

            minimum: 0

        - `BetaClearThinking20251015EditResponse object`

          - `type: "clear_thinking_20251015"`

            The type of context management edit applied.

            default: clear_thinking_20251015

          - `cleared_input_tokens: number`

            Number of input tokens cleared by this edit.

            minimum: 0

          - `cleared_thinking_turns: number`

            Number of thinking turns that were cleared.

            minimum: 0

    - `diagnostics: BetaDiagnostics or null`

      Request-level diagnostics. `null` when the request did not supply `diagnostics`, or when it did and no prompt-cache divergence was detected.

      - `cache_miss_reason: BetaCacheMissReason or null`

        Explains why the prompt cache could not fully reuse the prefix from the request identified by `diagnostics.previous_message_id`. `null` means diagnosis is still pending — the response was serialized before the background comparison completed.

        - `BetaCacheMissModelChanged object`

          A `cache_miss_reason` for a request whose `model` or `speed` differs from the previous request's.

          See the [cache diagnostics guide](https://platform.claude.com/docs/en/build-with-claude/cache-diagnostics?sdk=http#cache-miss-reason-types) to learn what to change for each reason.

          - `type: "model_changed"`

            default: model_changed

          - `cache_missed_input_tokens: number`

            Approximate number of input tokens that would have been read from cache had the prefix matched the previous request.

        - `BetaCacheMissSystemChanged object`

          A `cache_miss_reason` for a request whose `system` differs from the previous request's.

          See the [cache diagnostics guide](https://platform.claude.com/docs/en/build-with-claude/cache-diagnostics?sdk=http#cache-miss-reason-types) to learn what to change for each reason.

          - `type: "system_changed"`

            default: system_changed

          - `cache_missed_input_tokens: number`

            Approximate number of input tokens that would have been read from cache had the prefix matched the previous request.

        - `BetaCacheMissToolsChanged object`

          A `cache_miss_reason` for a request whose `tools` differ from the previous request's, for example because tools were added, removed, or reordered.

          See the [cache diagnostics guide](https://platform.claude.com/docs/en/build-with-claude/cache-diagnostics?sdk=http#cache-miss-reason-types) to learn what to change for each reason.

          - `type: "tools_changed"`

            default: tools_changed

          - `cache_missed_input_tokens: number`

            Approximate number of input tokens that would have been read from cache had the prefix matched the previous request.

        - `BetaCacheMissMessagesChanged object`

          A `cache_miss_reason` for a request whose `messages` differ from the previous request's in an earlier entry, instead of only having entries appended. The `model`, `system`, and `tools` match.

          See the [cache diagnostics guide](https://platform.claude.com/docs/en/build-with-claude/cache-diagnostics?sdk=http#cache-miss-reason-types) to learn what to change for each reason.

          - `type: "messages_changed"`

            default: messages_changed

          - `cache_missed_input_tokens: number`

            Approximate number of input tokens that would have been read from cache had the prefix matched the previous request.

        - `BetaCacheMissPreviousMessageNotFound object`

          A `cache_miss_reason` for when the API doesn't have a stored record of the request that `diagnostics.previous_message_id` references.

          This doesn't mean that this request changed.

          See the [cache diagnostics guide](https://platform.claude.com/docs/en/build-with-claude/cache-diagnostics?sdk=http#cache-miss-reason-types) to learn what to change for each reason.

          - `type: "previous_message_not_found"`

            default: previous_message_not_found

        - `BetaCacheMissUnavailable object`

          A `cache_miss_reason` for when the API can't give a diagnosis. The request itself was processed normally.

          This includes a request whose `model`, `system`, and `tools` match the previous request's but whose other prompt-affecting parameters, such as `thinking` or `tool_choice`, differ.

          See the [cache diagnostics guide](https://platform.claude.com/docs/en/build-with-claude/cache-diagnostics?sdk=http#cache-miss-reason-types) to learn what to change for each reason.

          - `type: "unavailable"`

            default: unavailable

    - `model: Model`

      The model that will complete your prompt.

      See [models](https://docs.anthropic.com/en/docs/models-overview) for additional details and options.

    - `role: "assistant"`

      Conversational role of the generated message.

      This will always be `"assistant"`.

      default: assistant

    - `stop_details: BetaStopDetails or null`

      Structured information about why model output stopped.

      This is `null` when the `stop_reason` has no additional detail to report.

      - `BetaRefusalStopDetails object`

        Structured information about a refusal.

        - `type: "refusal"`

          default: refusal

        - `category: "cyber" or "bio" or "frontier_llm" or 3 more or null`

          The policy category that triggered the refusal.

          `null` when the refusal doesn't map to a named category.

          - `"cyber"`

            The request could enable cyber harm, such as malware or exploit development. Benign cybersecurity work can also trigger this category.

          - `"bio"`

            The request could enable biological harm, such as dangerous lab methods. Beneficial life sciences work can also trigger this category.

          - `"frontier_llm"`

            The request may involve work that could speed up frontier AI development. Adjacent AI research work can also trigger this category.

          - `"reasoning_extraction"`

            The request asks the model to reproduce its internal reasoning in the response text. To get reasoning in a structured form instead, use [adaptive thinking](https://platform.claude.com/docs/en/build-with-claude/adaptive-thinking?sdk=http).

          - `"general_harms"`

            The request could be related to an area that was determined as harmful. Benign work might sometimes trigger this category.

          - `"cryptanalysis"`

            The request could help with research aimed at breaking widely used cryptography deployed in real-world systems, including legacy or deprecated schemes, or at solving the math problems that this cryptography relies on. Benign math and cybersecurity work can also trigger this category.

        - `explanation: string or null`

          Human-readable explanation of the refusal.

          This text is not guaranteed to be stable. `null` when no explanation is available for the category.

        - `fallback_credit_token: string or null`

          Opaque code that refunds the cache-miss cost when retrying this refused
          request on the fallback model. Pass it as `fallback_credit_token` on the
          retry request. Expires 5 minutes after the refusal.

          The retry is sent either with the same request body (`system`, `messages`,
          `tools`, and other render-shaping fields), or with the same body plus one
          appended `assistant` message whose content is the partial text (with any
          trailing whitespace stripped from the final text block) and paired
          server-tool blocks from this refusal — which also authorizes that
          appended turn as an assistant-prefill continuation on models that otherwise
          disallow prefill. A token minted mid-server-tool-loop whose partial content
          was continuable may only be redeemed the second way — if a same-body retry
          is rejected with a 400 saying the token must be redeemed by continuing the
          partial response, retry the second way instead. Either way: same workspace,
          same platform; a mismatch is a 400. Resending a token for an already-warm
          prefix is permitted but yields no additional credit.

          `null` when the refused model isn't eligible for a fallback credit.

        - `fallback_has_prefill_claim: boolean or null`

          Whether the accompanying `fallback_credit_token` may be redeemed with the
          appended-assistant retry form. Only set when `fallback_credit_token` is
          present.

          `true`: retry by resending the same request body plus one appended
          `assistant` message whose content is this response's `content` with any
          trailing whitespace stripped from the final text block and unpaired
          `tool_use` blocks omitted (the same appended-turn shape described on
          `fallback_credit_token`), with the token attached. `false`: retry by
          resending the original request body unchanged, with the token attached —
          the appended-assistant form is not available for this refusal (no
          continuable partial content, or the request uses `output_format` or a
          `tool_choice` that forces tool use). One exception: when the request used
          `output_format` or a forced `tool_choice` and the refusal arrived after
          server tools (including MCP connector tools) had already executed, the
          token may not be redeemable by either retry form; if the exact-body retry
          is then rejected with a 400 saying the token must be redeemed by
          continuing the partial response, discard the token and retry without it.

          Advisory: if an appended-assistant retry is rejected with a 400 despite
          `true`, fall back to resending the original request body with the token.

        - `recommended_model: string or null`

          The server's suggested retry target for this refusal. Populated when a fallback attempt could not be made (the fallback model's rate limit was exhausted, or it was overloaded); names the fallback model the caller can retry directly. Null otherwise.

        - `resumption: BetaRefusalStopDetailsResumption or null`

          Whether another model can take over the turn with a token. `null` when the request does not enable `resumption`. When it is set, `fallback_credit_token` and `fallback_has_prefill_claim` are `null`.

          - `BetaResumptionAvailableOnOtherModel object`

            This refusal has a token for another model.

            - `type: "available_on_other_model"`

              default: available_on_other_model

            - `token: string`

              Opaque token that lets another model take over the turn. Send the request again with `model` set to a permitted fallback target of the model that refused, without `fallbacks`, and with `resumption` set to `{"type": "enabled", "token": "..."}`, using this value as the token. To continue the turn, end `messages` in all of the complete blocks of the turn. To start again, send none of them. The token expires 5 minutes after the refusal.

          - `BetaResumptionUnavailable object`

            This stop has no token.

            - `type: "unavailable"`

              default: unavailable

      - `BetaPauseStopDetails object`

        The server paused the turn. The caller continues it by sending the request again with the response's content at the end of `messages` in an `assistant` message. That request also sends the token, or disables `resumption`.

        - `type: "pause_turn"`

          default: pause_turn

        - `resumption: BetaStopDetailsResumption`

          Whether this stop has a token.

          - `BetaResumptionAvailable object`

            This stop has a token.

            - `type: "available"`

              default: available

            - `token: string`

              Opaque token that continues the turn. Send the request again with the response's content at the end of `messages` in an `assistant` message, and `resumption` set to `{"type": "enabled", "token": "..."}`, using this value as the token.

              Store the token and send it back unchanged, within 24 hours. It can be far larger than the rest of the response, and its size and encoding can change.

          - `BetaResumptionUnavailable object`

            This stop has no token.

      - `BetaMaxTokensStopDetails object`

        The response reached `max_tokens`.

        - `type: "max_tokens"`

          default: max_tokens

        - `resumption: BetaStopDetailsResumption`

          Whether this stop has a token.

      - `BetaServerTimeoutStopDetails object`

        The response reached the server timeout.

        - `type: "server_timeout"`

          default: server_timeout

        - `resumption: BetaStopDetailsResumption`

          Whether this stop has a token.

      - `BetaEndTurnStopDetails object`

        The model reached a natural stopping point.

        - `type: "end_turn"`

          default: end_turn

      - `BetaToolUseStopDetails object`

        The model called one or more tools.

        - `type: "tool_use"`

          default: tool_use

      - `BetaStopSequenceStopDetails object`

        The model wrote a stop sequence.

        - `type: "stop_sequence"`

          default: stop_sequence

      - `BetaCompactionStopDetails object`

        The server compacted the conversation.

        - `type: "compaction"`

          default: compaction

      - `BetaModelContextWindowExceededStopDetails object`

        The turn filled the model's context window.

        - `type: "model_context_window_exceeded"`

          default: model_context_window_exceeded

      - `BetaSchemaEnforcementFailedStopDetails object`

        The model's output didn't match your schema.

        - `type: "schema_enforcement_failed"`

          default: schema_enforcement_failed

    - `stop_reason: BetaStopReason or null`

      The reason the response stopped.

      Possible values:

      * `"end_turn"`: The model reached a natural stopping point.
      * `"max_tokens"`: The response reached your `max_tokens` limit or the model's maximum.
      * `"stop_sequence"`: The model generated one of your `stop_sequences`.
      * `"tool_use"`: The model called one or more tools.
      * `"pause_turn"`: The API paused a long-running turn. To continue, send the response back as-is in another request.
      * `"refusal"`: Streaming classifiers intervened to handle a possible policy violation.
      * `"model_context_window_exceeded"`: The model reached its context window limit.
      * `"schema_enforcement_failed"`: The model's output didn't match the schema of your output format or strict tool. Discard the response, and don't run its tool calls.

      This value is null only in the `message_start` event of a streaming response.

      - `"end_turn"`

      - `"max_tokens"`

      - `"stop_sequence"`

      - `"tool_use"`

      - `"pause_turn"`

      - `"server_timeout"`

      - `"compaction"`

      - `"refusal"`

      - `"model_context_window_exceeded"`

      - `"schema_enforcement_failed"`

    - `stop_sequence: string or null`

      Which custom stop sequence was generated, if any.

      This value will be a non-null string if one of your custom stop sequences was generated.

    - `usage: BetaUsage`

      Billing and rate-limit usage.

      Anthropic's API bills and rate-limits by token counts, as tokens represent the underlying cost to our systems.

      Under the hood, the API transforms requests into a format suitable for the model. The model's output then goes through a parsing stage before becoming an API response. As a result, the token counts in `usage` will not match one-to-one with the exact visible content of an API request or response.

      For example, `output_tokens` will be non-zero, even for an empty string response from Claude.

      Total input tokens in a request is the summation of `input_tokens`, `cache_creation_input_tokens`, and `cache_read_input_tokens`.

      - `cache_creation: BetaCacheCreation or null`

        Breakdown of cached tokens by TTL

        - `ephemeral_1h_input_tokens: number`

          The number of input tokens used to create the 1 hour cache entry.

          default: 0, minimum: 0

        - `ephemeral_5m_input_tokens: number`

          The number of input tokens used to create the 5 minute cache entry.

          default: 0, minimum: 0

      - `cache_creation_input_tokens: number or null`

        The number of input tokens used to create the cache entry.

        minimum: 0

      - `cache_read_input_tokens: number or null`

        The number of input tokens read from the cache.

        minimum: 0

      - `fallback_credit: BetaFallbackCreditUsage or null`

        Outcome of the `fallback_credit_token` presented on this request.

        Present on every response to a non-batch request that carried a
        `fallback_credit_token`, in either redemption mode; absent otherwise (batch
        items accept and ignore the token and carry no outcome object).

        - `status: BetaFallbackCreditRedeemed or BetaFallbackCreditNotApplied`

          Whether the fallback-credit reprice was applied to this response's billing.

          A union discriminated on `type`. `redeemed`: the retry is billed as if
          the conversation had been on the retry model all along — including when the
          resulting shift is zero because there was nothing to move. `not_applied`:
          no reprice was applied; the arm's `reason` says why.

          - `BetaFallbackCreditRedeemed object`

            The reprice was applied: the retry is billed as if the conversation
            had been on the retry model all along.

            - `type: "redeemed"`

              default: redeemed

          - `BetaFallbackCreditNotApplied object`

            No reprice was applied; `reason` says why.

            - `type: "not_applied"`

              default: not_applied

            - `reason: "body_mismatch" or "continuation_excluded" or "continuation_only" or 9 more`

              Why the reprice was not applied.

              A closed enum; additions to the redemption-check vocabulary arrive as
              deliberate schema updates.

              - `"body_mismatch"`

              - `"continuation_excluded"`

              - `"continuation_only"`

              - `"expired"`

              - `"invalid_target_model"`

              - `"not_enabled"`

              - `"reprice_unavailable"`

              - `"temporarily_unavailable"`

              - `"variant_fields_present"`

              - `"wrong_organization"`

              - `"wrong_platform"`

              - `"wrong_workspace"`

            - `remove_to_redeem: optional array of string or null`

              Request fields to remove before retrying, so the retry can redeem this
              token.

              Present exactly when `reason` is `variant_fields_present` — never null,
              never an empty array; absent otherwise. Fields are named only from your own request, and only after
              the sealed variant hash matched. A served best-effort retry has already
              been billed at normal price; nothing redeems retroactively, but a corrected
              re-send inside the token's five-minute window can still redeem.

      - `inference_geo: string or null`

        The geographic region where inference was performed for this request.

      - `input_tokens: number`

        The number of input tokens which were used.

        minimum: 0

      - `iterations: BetaIterationsUsage or null`

        Per-iteration token usage breakdown.

        Each entry represents one sampling iteration, with its own input/output token counts and cache statistics, discriminated by `type`. For `message` entries (model sampling iterations, such as the turns of a server-side tool use loop), this allows you to:

        - Calculate the context window size from the last `message` entry
        - Understand token accumulation across server-side tool use loops

        A `compaction` entry reports the token usage of the compaction operation itself — the server-side request that summarizes the context being closed — NOT the size of the context that was compacted away, and its token counts can be much smaller than that closed context (for example, a compaction that closes a ~200k-token context can report only a few thousand tokens). Do not derive the context window size from a `compaction` entry, even when it is the last entry. A `compaction` entry's tokens are not included in the top-level `usage` fields. When an input-token trigger is in effect (the default — 150,000 tokens unless configured otherwise), each `compaction` entry closes a context that had reached at least that threshold, though the context can exceed it by the final iteration's output and tool results.

        - `BetaMessageIterationUsage object`

          Token usage for a sampling iteration.

          - `type: "message"`

            Usage for a sampling iteration

            default: message

          - `cache_creation: BetaCacheCreation or null`

            Breakdown of cached tokens by TTL

          - `cache_creation_input_tokens: number`

            The number of input tokens used to create the cache entry.

            default: 0, minimum: 0

          - `cache_read_input_tokens: number`

            The number of input tokens read from the cache.

            default: 0, minimum: 0

          - `input_tokens: number`

            The number of input tokens which were used.

            minimum: 0

          - `model: Model or null`

            The model that will complete your prompt.

            See [models](https://docs.anthropic.com/en/docs/models-overview) for additional details and options.

          - `output_tokens: number`

            The number of output tokens which were used.

            minimum: 0

        - `BetaCompactionIterationUsage object`

          Token usage for a compaction iteration.

          - `type: "compaction"`

            Usage for a compaction iteration

            default: compaction

          - `cache_creation: BetaCacheCreation or null`

            Breakdown of cached tokens by TTL

          - `cache_creation_input_tokens: number`

            The number of input tokens used to create the cache entry.

            default: 0, minimum: 0

          - `cache_read_input_tokens: number`

            The number of input tokens read from the cache.

            default: 0, minimum: 0

          - `input_tokens: number`

            The number of input tokens which were used.

            minimum: 0

          - `output_tokens: number`

            The number of output tokens which were used.

            minimum: 0

        - `BetaAdvisorMessageIterationUsage object`

          Token usage for an advisor sub-inference iteration.

          - `type: "advisor_message"`

            Usage for an advisor sub-inference iteration

            default: advisor_message

          - `cache_creation: BetaCacheCreation or null`

            Breakdown of cached tokens by TTL

          - `cache_creation_input_tokens: number`

            The number of input tokens used to create the cache entry.

            default: 0, minimum: 0

          - `cache_read_input_tokens: number`

            The number of input tokens read from the cache.

            default: 0, minimum: 0

          - `input_tokens: number`

            The number of input tokens which were used.

            minimum: 0

          - `model: Model`

            The model that will complete your prompt.

            See [models](https://docs.anthropic.com/en/docs/models-overview) for additional details and options.

          - `output_tokens: number`

            The number of output tokens which were used.

            minimum: 0

        - `BetaFallbackMessageIterationUsage object`

          Token usage for the fallback-model attempt of a server-side fallback request.

          The terminal entry of a fallback-served turn: when a fallback hop's
          output is the returned message, the entry for the iteration that
          completed it carries this type in place of `message`. A declined hop
          and the serving hop's earlier tool-loop iterations produce `message`
          entries. Whether a fallback model served the response is signalled by
          the presence of this entry in `usage.iterations`.

          - `type: "fallback_message"`

            Usage for the fallback-model attempt that served the response

            default: fallback_message

          - `cache_creation: BetaCacheCreation or null`

            Breakdown of cached tokens by TTL

          - `cache_creation_input_tokens: number`

            The number of input tokens used to create the cache entry.

            default: 0, minimum: 0

          - `cache_read_input_tokens: number`

            The number of input tokens read from the cache.

            default: 0, minimum: 0

          - `input_tokens: number`

            The number of input tokens which were used.

            minimum: 0

          - `model: Model`

            The model that will complete your prompt.

            See [models](https://docs.anthropic.com/en/docs/models-overview) for additional details and options.

          - `output_tokens: number`

            The number of output tokens which were used.

            minimum: 0

      - `output_tokens: number`

        The number of output tokens which were used.

        minimum: 0

      - `output_tokens_details: BetaOutputTokensDetails or null`

        Breakdown of output tokens by category.

        `output_tokens` remains the inclusive, authoritative total used for billing.
        This object provides a read-only decomposition for observability — for example,
        how many of the billed output tokens were spent on internal reasoning that may
        have been summarized before being returned to you.

        - `thinking_tokens: number`

          Number of output tokens the model generated as internal reasoning, including
          the thinking-block delimiter tokens.

          Reflects the raw reasoning the model produced, not the (possibly shorter)
          summarized thinking text returned in the response body. It may differ from the model's exact
          generation count by a small number of tokens. Always ≤ `output_tokens`;
          `output_tokens - thinking_tokens` approximates the non-reasoning output.

          default: 0, minimum: 0

      - `server_tool_use: BetaServerToolUsage or null`

        The number of server tool requests.

        - `web_fetch_requests: number`

          The number of web fetch tool requests.

          default: 0, minimum: 0

        - `web_search_requests: number`

          The number of web search tool requests.

          default: 0, minimum: 0

      - `service_tier: "standard" or "priority" or "batch" or null`

        If the request used the priority, standard, or batch tier.

        - `"standard"`

        - `"priority"`

        - `"batch"`

      - `speed: "standard" or "fast" or null`

        The inference speed mode used for this request.

        - `"standard"`

        - `"fast"`

    - `incomplete_content: optional array of BetaIncompleteContentBlock`

      The block that was left out of `content` because the response stopped before the block finished. `[]` when no block was left out or the block is not shown, and in `message_start`: a streaming client builds the list from the block that closes with `incomplete: true`. Do not send an item back in a request.

      - `BetaIncompleteTextBlock object`

        - `type: "incomplete_text"`

          default: incomplete_text

        - `citations: array of BetaTextCitation or null`

          - `BetaCitationCharLocation object`

          - `BetaCitationPageLocation object`

          - `BetaCitationContentBlockLocation object`

          - `BetaCitationsWebSearchResultLocation object`

          - `BetaCitationSearchResultLocation object`

        - `text: string`

      - `BetaIncompleteThinkingBlock object`

        - `type: "incomplete_thinking"`

          default: incomplete_thinking

        - `thinking: string`

      - `BetaIncompleteToolUseBlock object`

        - `type: "incomplete_tool_use"`

          default: incomplete_tool_use

        - `name: string`

        - `partial_json: string`

          The input so far. It can be empty, and it can be invalid JSON.

        - `tool_use_id: string`

        - `toolset_name: string or null`

        - `caller: optional BetaToolUseCaller`

          Which party invoked the tool call: the model directly, or a server tool on its behalf.

          - `BetaDirectCaller object`

            Tool invocation directly from the model.

          - `BetaServerToolCaller object`

            Tool invocation generated by a server-side tool.

          - `BetaServerToolCaller20260120 object`

      - `BetaIncompleteServerToolUseBlock object`

        - `type: "incomplete_server_tool_use"`

          default: incomplete_server_tool_use

        - `name: string`

        - `partial_json: string`

          The input so far. It can be empty, and it can be invalid JSON.

        - `tool_use_id: string`

        - `caller: optional BetaToolUseCaller`

          Which party invoked the tool call: the model directly, or a server tool on its behalf.

      - `BetaIncompleteMCPToolUseBlock object`

        - `type: "incomplete_mcp_tool_use"`

          default: incomplete_mcp_tool_use

        - `name: string`

        - `partial_json: string`

          The input so far. It can be empty, and it can be invalid JSON.

        - `server_name: string`

        - `tool_use_id: string`

    - `input_transformations: optional array of BetaInputTransformation or null`

      Changes the API made to the request's input before showing it to the model,
      and blocks that failed a binding check but were left unchanged: one entry per
      block, in request order. Two entry types today. `thinking_dropped` — a
      `thinking`, `redacted_thinking` or `connector_text` block from the request's
      `messages` that was removed from the prompt instead of being shown to the
      model because it failed a binding check. `thinking_mismatch_allowed` — a
      `thinking` or `redacted_thinking` block that failed the conversation check
      (the conversation before it differs from the one it was created in, or it
      carries no record of one on a model that requires it) and was shown to the
      model all the same, because that check is not enforced for this request.
      More entry types may be added over time; ignore types you do not recognize.

      Requires `anthropic-beta: thinking-binding-controls-2026-08-01`. With this
      header, models that support extended thinking always return this array, even
      if it's empty (`[]`). Without the header, the API can still remove blocks but
      won't report them. Removed blocks don't count toward `usage.input_tokens`;
      blocks left in place do. When streaming, the array arrives in `message_start`.
      If a `message_delta` event sends the array again, use the last copy. After a
      mid-stream server-side model fallback, that copy lists the entries for the
      model that served the response.

      - `BetaThinkingDroppedInputTransformation object`

        - `type: "thinking_dropped"`

          Always `thinking_dropped` for this entry type.

          default: thinking_dropped

        - `path: string`

          Where the removed block was in your request, as `messages.{i}.content.{j}`:
          `i` indexes the `messages` array you sent and `j` that message's `content`
          array — the same form error messages use.

        - `reason: "model_binding_mismatch" or "prefix_binding_mismatch" or "organization_binding_mismatch" or "end_user_binding_mismatch"`

          Which binding check removed the block: `model_binding_mismatch` — it was
          created by a model whose reasoning the requested model may not read;
          `prefix_binding_mismatch` — the conversation before it differs from the
          conversation it was created in (the rest of that turn's consecutive thinking
          blocks are removed with it, each with this reason);
          `organization_binding_mismatch` — it was created under a different
          organization (an Anthropic organization, AWS account or Google Cloud project)
          and this organization is not one of its additional organizations;
          `end_user_binding_mismatch` — it was created for a different end user, or
          was removed by the consumer-organization binding. A block that would fail
          several checks reports one reason, in this order of precedence:
          `organization_binding_mismatch`, `end_user_binding_mismatch`,
          `model_binding_mismatch`, `prefix_binding_mismatch`.

          - `"model_binding_mismatch"`

          - `"prefix_binding_mismatch"`

          - `"organization_binding_mismatch"`

          - `"end_user_binding_mismatch"`

      - `BetaThinkingMismatchAllowedInputTransformation object`

        - `type: "thinking_mismatch_allowed"`

          Always `thinking_mismatch_allowed` for this entry type.

          default: thinking_mismatch_allowed

        - `path: string`

          Where the block is in your request, as `messages.{i}.content.{j}`:
          `i` indexes the `messages` array you sent and `j` that message's `content`
          array — the same form error messages use.

        - `reason: "model_binding_mismatch" or "prefix_binding_mismatch" or "organization_binding_mismatch" or "end_user_binding_mismatch"`

          Which binding check the block failed; the block was shown to the model all
          the same. Always `prefix_binding_mismatch` today — the conversation before
          the block differs from the conversation it was created in, or the block
          carries no record of one on a model that requires it. Were the check
          enforced for this request, the block would have been removed or the request
          rejected (`thinking.block_binding.prefix_mismatch_behavior`). A removal also
          takes the rest of that turn's consecutive thinking blocks, whereas here each
          block is checked on its own, so `thinking_mismatch_allowed` entries are a
          lower bound on what enforcement would remove.

          - `"model_binding_mismatch"`

          - `"prefix_binding_mismatch"`

          - `"organization_binding_mismatch"`

          - `"end_user_binding_mismatch"`

### Beta Compliance Review Federated Actor

- `BetaComplianceReviewFederatedActor object`

  The cloud identity that sent the message through Claude Models on Google Cloud (Anthropic managed) or Claude Platform on AWS.

  - `type: "federated_actor"`

  - `provider: BetaComplianceReviewFederatedActorProvider`

    The cloud account that the identity called from. New types can appear, so accept a type that you don't know.

    - `BetaComplianceReviewAWSProvider object`

      An AWS account.

      - `type: "aws"`

      - `account_id: string`

        The ID of the AWS account.

      - `signed_principal: string`

        The ARN of the caller's IAM principal, which AWS signed.

    - `BetaComplianceReviewGCPProvider object`

      A Google Cloud project.

      - `type: "gcp"`

      - `project_number: string`

        The number of the Google Cloud project.

  - `subject: string`

    The identity, as its cloud names it. On AWS, the ARN of the caller's session, or of its IAM principal when there is none. The last part of a role session's ARN is the session name, which the caller may have chosen. AWS signed `provider.signed_principal`.

### Beta Compliance Review Federated Actor Provider

- `BetaComplianceReviewFederatedActorProvider = BetaComplianceReviewAWSProvider or BetaComplianceReviewGCPProvider`

  The cloud account that a federated actor called from.

  - `BetaComplianceReviewAWSProvider object`

    An AWS account.

    - `type: "aws"`

    - `account_id: string`

      The ID of the AWS account.

    - `signed_principal: string`

      The ARN of the caller's IAM principal, which AWS signed.

  - `BetaComplianceReviewGCPProvider object`

    A Google Cloud project.

    - `type: "gcp"`

    - `project_number: string`

      The number of the Google Cloud project.

### Beta Compliance Review GCP Provider

- `BetaComplianceReviewGCPProvider object`

  A Google Cloud project.

  - `type: "gcp"`

  - `project_number: string`

    The number of the Google Cloud project.

### Beta Compliance Review Item

- `BetaComplianceReviewItem object`

  One stored item that the organization it belongs to can read for review.

  - `type: "compliance_review_item"`

    The object type, always `compliance_review_item`.

  - `actor: BetaComplianceReviewActor or null`

    For a message, who it is attributed to. Null when no sender was recorded. New types can appear, so accept a type that you don't know.

    - `BetaComplianceReviewUserActor object`

      A user: the signed-in user who sent the message, the user that the sending API key is linked to, or the creator of a key in a Claude Code Workspace.

      - `type: "user_actor"`

      - `email_address: string or null`

        The user's email address. Set only for a current member of an organization that the API key can read.

      - `user_id: string`

        The ID of the user (`user_...`).

    - `BetaComplianceReviewAPIActor object`

      An API key, when the message is attributed to no user or service account.

      - `type: "api_actor"`

      - `api_key_id: string`

        The ID of the API key (`apikey_...`).

    - `BetaComplianceReviewServiceAccountActor object`

      A service account.

      - `type: "service_account_actor"`

      - `service_account_id: string`

        The ID of the service account (`svac_...`).

    - `BetaComplianceReviewFederatedActor object`

      The cloud identity that sent the message through Claude Models on Google Cloud (Anthropic managed) or Claude Platform on AWS.

      - `type: "federated_actor"`

      - `provider: BetaComplianceReviewFederatedActorProvider`

        The cloud account that the identity called from. New types can appear, so accept a type that you don't know.

        - `BetaComplianceReviewAWSProvider object`

          An AWS account.

          - `type: "aws"`

          - `account_id: string`

            The ID of the AWS account.

          - `signed_principal: string`

            The ARN of the caller's IAM principal, which AWS signed.

        - `BetaComplianceReviewGCPProvider object`

          A Google Cloud project.

          - `type: "gcp"`

          - `project_number: string`

            The number of the Google Cloud project.

      - `subject: string`

        The identity, as its cloud names it. On AWS, the ARN of the caller's session, or of its IAM principal when there is none. The last part of a role session's ARN is the session name, which the caller may have chosen. AWS signed `provider.signed_principal`.

  - `content_expires_at: string`

    Read the item, and save any copy you need, by this time. The item can stop being readable sooner.

    format: date-time

  - `created_at: string`

    For a message, when Anthropic received the call.

    format: date-time

  - `details: BetaComplianceReviewItemDetails`

    What is particular to this kind of item. New types can appear, so accept a type that you don't know.

    - `BetaComplianceReviewMessageDetails object`

      A message sent to Claude.

      - `type: "message"`

      - `content: BetaComplianceReviewMessageContent or null`

        The stored request and response. Null when `content_unavailable_reason` is set. New types can appear, so accept a type that you don't know.

        - `BetaComplianceReviewCreateMessageContent object`

          A request to create a message, and its response.

          - `type: "create_message"`

          - `request: map[unknown]`

            The `POST /v1/messages` request body, without thinking blocks or unpublished fields. For a user's message from an Anthropic app, such as Claude Code, `system` is a placeholder.

          - `response: BetaMessage or null`

            The model's `Message`, without thinking blocks or unpublished fields. Null when no response was stored, for example because the client disconnected.

            - `type: "message"`

              Object type.

              For Messages, this is always `"message"`.

              default: message

            - `id: string`

              Unique object identifier.

              The format and length of IDs may change over time.

            - `container: BetaContainer or null`

              Information about the container used in this request.

              This will be non-null if a container tool (e.g. code execution) was used.

              - `id: string`

                Identifier for the container used in this request

              - `expires_at: string`

                The time at which the container will expire.

                format: date-time

              - `skills: array of BetaContainerSkill or null`

                Skills loaded in the container

                - `type: "anthropic" or "custom"`

                  Type of skill - either 'anthropic' (built-in) or 'custom' (user-defined)

                  - `"anthropic"`

                  - `"custom"`

                - `skill_id: string`

                  Skill ID

                  minLength: 1, maxLength: 64

                - `version: string`

                  The resolved version: a skill version ID for custom skills.

                  minLength: 1, maxLength: 64

            - `content: array of BetaContentBlock`

              Content generated by the model.

              This is an array of content blocks, each of which has a `type` that determines its shape.

              Example:

              ```json
              [{"type": "text", "text": "Hi, I'm Claude."}]
              ```

              If the request input `messages` ended with an `assistant` turn, then the response `content` will continue directly from that last turn. You can use this to constrain the model's output.

              For example, if the input `messages` were:

              ```json
              [
                {"role": "user", "content": "What's the Greek name for Sun? (A) Sol (B) Helios (C) Sun"},
                {"role": "assistant", "content": "The best answer is ("}
              ]
              ```

              Then the response `content` might be:

              ```json
              [{"type": "text", "text": "B)"}]
              ```

              - `BetaTextBlock object`

                - `type: "text"`

                  default: text

                - `citations: array of BetaTextCitation or null`

                  Citations supporting the text block.

                  The type of citation returned will depend on the type of document being cited. Citing a PDF results in `page_location`, plain text results in `char_location`, and content document results in `content_block_location`.

                  - `BetaCitationCharLocation object`

                    - `type: "char_location"`

                      default: char_location

                    - `cited_text: string`

                    - `document_index: number`

                      minimum: 0

                    - `document_title: string or null`

                    - `end_char_index: number`

                    - `file_id: string or null`

                    - `start_char_index: number`

                      minimum: 0

                  - `BetaCitationPageLocation object`

                    - `type: "page_location"`

                      default: page_location

                    - `cited_text: string`

                    - `document_index: number`

                      minimum: 0

                    - `document_title: string or null`

                    - `end_page_number: number`

                    - `file_id: string or null`

                    - `start_page_number: number`

                      minimum: 1

                  - `BetaCitationContentBlockLocation object`

                    - `type: "content_block_location"`

                      default: content_block_location

                    - `cited_text: string`

                      The full text of the cited block range, concatenated.

                      Always equals the contents of `content[start_block_index:end_block_index]` joined together. The text block is the minimal citable unit; this field is never a substring of a single block. Not counted toward output tokens, and not counted toward input tokens when sent back in subsequent turns.

                    - `document_index: number`

                      minimum: 0

                    - `document_title: string or null`

                    - `end_block_index: number`

                      Exclusive 0-based end index of the cited block range in the source's `content` array.

                      Always greater than `start_block_index`; a single-block citation has `end_block_index = start_block_index + 1`.

                    - `file_id: string or null`

                    - `start_block_index: number`

                      0-based index of the first cited block in the source's `content` array.

                      minimum: 0

                  - `BetaCitationsWebSearchResultLocation object`

                    - `type: "web_search_result_location"`

                      default: web_search_result_location

                    - `cited_text: string`

                    - `encrypted_index: string`

                    - `title: string or null`

                      maxLength: 512

                    - `url: string`

                  - `BetaCitationSearchResultLocation object`

                    - `type: "search_result_location"`

                      default: search_result_location

                    - `cited_text: string`

                      The full text of the cited block range, concatenated.

                      Always equals the contents of `content[start_block_index:end_block_index]` joined together. The text block is the minimal citable unit; this field is never a substring of a single block. Not counted toward output tokens, and not counted toward input tokens when sent back in subsequent turns.

                    - `end_block_index: number`

                      Exclusive 0-based end index of the cited block range in the source's `content` array.

                      Always greater than `start_block_index`; a single-block citation has `end_block_index = start_block_index + 1`.

                    - `search_result_index: number`

                      0-based index of the cited search result among all `search_result` content blocks in the request, in the order they appear across messages and tool results.

                      Counted separately from `document_index`; server-side web search results are not included in this count.

                      minimum: 0

                    - `source: string`

                    - `start_block_index: number`

                      0-based index of the first cited block in the source's `content` array.

                      minimum: 0

                    - `title: string or null`

                - `text: string`

              - `BetaThinkingBlock object`

                - `type: "thinking"`

                  default: thinking

                - `signature: string`

                  A value used to verify that this thinking block was generated by Claude when it is passed back to the API.

                  This is an opaque field and should not be interpreted or parsed. When passing thinking blocks back to the API (required when using tools with extended thinking), pass them back exactly as received, with this field intact.

                  See [extended thinking](https://platform.claude.com/docs/en/build-with-claude/extended-thinking?sdk=http) for details.

                - `thinking: string`

                  The text of Claude's thinking process for this block.

              - `BetaRedactedThinkingBlock object`

                - `type: "redacted_thinking"`

                  default: redacted_thinking

                - `data: string`

                  The contents of this redacted thinking block, returned when portions of the model's thinking were safety-redacted. This field is opaque and encrypted, with no readable content.

                  Pass `redacted_thinking` blocks back to the API unchanged when continuing a multi-turn conversation.

                  See [extended thinking](https://platform.claude.com/docs/en/build-with-claude/extended-thinking?sdk=http#redacted-thinking-blocks) for details.

              - `BetaToolUseBlock object`

                - `type: "tool_use"`

                  default: tool_use

                - `id: string`

                  pattern: ^[a-zA-Z0-9_-]+$

                - `input: map[unknown]`

                - `name: string`

                  minLength: 1

                - `caller: optional BetaDirectCaller or BetaServerToolCaller or BetaServerToolCaller20260120`

                  - `BetaDirectCaller object`

                    Tool invocation directly from the model.

                    - `type: "direct"`

                  - `BetaServerToolCaller object`

                    Tool invocation generated by a server-side tool.

                    - `type: "code_execution_20250825"`

                    - `tool_id: string`

                      pattern: ^srvtoolu_[a-zA-Z0-9_]+$

                  - `BetaServerToolCaller20260120 object`

                    - `type: "code_execution_20260120"`

                    - `tool_id: string`

                      pattern: ^srvtoolu_[a-zA-Z0-9_]+$

                - `toolset_name: optional string or null`

                  For a toolset member tool_use, the toolset family.

                  minLength: 1, maxLength: 64, pattern: ^[a-zA-Z0-9_-]+$

              - `BetaServerToolUseBlock object`

                - `type: "server_tool_use"`

                  default: server_tool_use

                - `id: string`

                  pattern: ^srvtoolu_[a-zA-Z0-9_]+$

                - `input: map[unknown]`

                - `name: "advisor" or "web_search" or "web_fetch" or 5 more`

                  - `"advisor"`

                  - `"web_search"`

                  - `"web_fetch"`

                  - `"code_execution"`

                  - `"bash_code_execution"`

                  - `"text_editor_code_execution"`

                  - `"tool_search_tool_regex"`

                  - `"tool_search_tool_bm25"`

                - `caller: optional BetaDirectCaller or BetaServerToolCaller or BetaServerToolCaller20260120`

                  - `BetaDirectCaller object`

                    Tool invocation directly from the model.

                  - `BetaServerToolCaller object`

                    Tool invocation generated by a server-side tool.

                  - `BetaServerToolCaller20260120 object`

              - `BetaWebSearchToolResultBlock object`

                - `type: "web_search_tool_result"`

                  default: web_search_tool_result

                - `content: BetaWebSearchToolResultBlockContent`

                  - `BetaWebSearchToolResultErrorObject object`

                    - `type: "web_search_tool_result_error"`

                      default: web_search_tool_result_error

                    - `error_code: BetaWebSearchToolResultErrorCode`

                      - `"invalid_tool_input"`

                      - `"unavailable"`

                      - `"max_uses_exceeded"`

                      - `"too_many_requests"`

                      - `"query_too_long"`

                      - `"request_too_large"`

                  - `array of BetaWebSearchResultBlock`

                    - `type: "web_search_result"`

                      default: web_search_result

                    - `encrypted_content: string`

                    - `page_age: string or null`

                    - `title: string`

                    - `url: string`

                - `tool_use_id: string`

                  pattern: ^srvtoolu_[a-zA-Z0-9_]+$

                - `caller: optional BetaDirectCaller or BetaServerToolCaller or BetaServerToolCaller20260120`

                  - `BetaDirectCaller object`

                    Tool invocation directly from the model.

                  - `BetaServerToolCaller object`

                    Tool invocation generated by a server-side tool.

                  - `BetaServerToolCaller20260120 object`

              - `BetaWebFetchToolResultBlock object`

                - `type: "web_fetch_tool_result"`

                  default: web_fetch_tool_result

                - `content: BetaWebFetchToolResultErrorBlock or BetaWebFetchBlock`

                  - `BetaWebFetchToolResultErrorBlock object`

                    - `type: "web_fetch_tool_result_error"`

                      default: web_fetch_tool_result_error

                    - `error_code: BetaWebFetchToolResultErrorCode`

                      - `"invalid_tool_input"`

                      - `"url_too_long"`

                      - `"url_not_allowed"`

                      - `"url_not_in_prior_context"`

                      - `"url_not_accessible"`

                      - `"unsupported_content_type"`

                      - `"too_many_requests"`

                      - `"max_uses_exceeded"`

                      - `"unavailable"`

                      - `"content_too_large"`

                  - `BetaWebFetchBlock object`

                    - `type: "web_fetch_result"`

                      default: web_fetch_result

                    - `content: BetaDocumentBlock`

                      - `type: "document"`

                        default: document

                      - `citations: BetaCitationConfig or null`

                        Citation configuration for the document

                        - `enabled: boolean`

                          default: false

                      - `source: BetaBase64PDFSource or BetaPlainTextSource`

                        - `BetaBase64PDFSource object`

                          - `type: "base64"`

                          - `data: string`

                            format: byte

                          - `media_type: "application/pdf"`

                        - `BetaPlainTextSource object`

                          - `type: "text"`

                          - `data: string`

                          - `media_type: "text/plain"`

                      - `title: string or null`

                        The title of the document

                    - `retrieved_at: string or null`

                      ISO 8601 timestamp when the content was retrieved

                    - `url: string`

                      Fetched content URL

                - `tool_use_id: string`

                  pattern: ^srvtoolu_[a-zA-Z0-9_]+$

                - `caller: optional BetaDirectCaller or BetaServerToolCaller or BetaServerToolCaller20260120`

                  - `BetaDirectCaller object`

                    Tool invocation directly from the model.

                  - `BetaServerToolCaller object`

                    Tool invocation generated by a server-side tool.

                  - `BetaServerToolCaller20260120 object`

              - `BetaAdvisorToolResultBlock object`

                - `type: "advisor_tool_result"`

                  default: advisor_tool_result

                - `content: BetaAdvisorToolResultErrorObject or BetaAdvisorResultBlock or BetaAdvisorRedactedResultBlock`

                  - `BetaAdvisorToolResultErrorObject object`

                    - `type: "advisor_tool_result_error"`

                      default: advisor_tool_result_error

                    - `error_code: "max_uses_exceeded" or "prompt_too_long" or "too_many_requests" or 4 more`

                      - `"max_uses_exceeded"`

                      - `"prompt_too_long"`

                      - `"too_many_requests"`

                      - `"overloaded"`

                      - `"unavailable"`

                      - `"execution_time_exceeded"`

                      - `"model_not_found"`

                  - `BetaAdvisorResultBlock object`

                    - `type: "advisor_result"`

                      default: advisor_result

                    - `stop_reason: string or null`

                      The advisor sub-inference's stop reason (same values as the top-level message `stop_reason`). `max_tokens` indicates the advisor's output was truncated at the tool's `max_tokens` value or the advisor model's policy cap.

                    - `text: string`

                  - `BetaAdvisorRedactedResultBlock object`

                    - `type: "advisor_redacted_result"`

                      default: advisor_redacted_result

                    - `encrypted_content: string`

                      Opaque blob containing the advisor's output. Round-trip verbatim; do not inspect or modify.

                    - `stop_reason: string or null`

                      The advisor sub-inference's stop reason (same values as the top-level message `stop_reason`).

                - `tool_use_id: string`

                  pattern: ^srvtoolu_[a-zA-Z0-9_]+$

              - `BetaCodeExecutionToolResultBlock object`

                - `type: "code_execution_tool_result"`

                  default: code_execution_tool_result

                - `content: BetaCodeExecutionToolResultBlockContent`

                  - `BetaCodeExecutionToolResultErrorObject object`

                    - `type: "code_execution_tool_result_error"`

                      default: code_execution_tool_result_error

                    - `error_code: BetaCodeExecutionToolResultErrorCode`

                      - `"invalid_tool_input"`

                      - `"unavailable"`

                      - `"too_many_requests"`

                      - `"execution_time_exceeded"`

                  - `BetaCodeExecutionResultBlock object`

                    - `type: "code_execution_result"`

                      default: code_execution_result

                    - `content: array of BetaCodeExecutionOutputBlock`

                      - `type: "code_execution_output"`

                        default: code_execution_output

                      - `file_id: string`

                    - `return_code: number`

                    - `stderr: string`

                    - `stdout: string`

                  - `BetaEncryptedCodeExecutionResultBlock object`

                    The output and exit code of Python code that Claude ran with the code execution tool, with standard output in encrypted form.

                    The API returns this block in place of `code_execution_result` when the code called the web search tool.

                    See the [programmatic tool calling guide](https://platform.claude.com/docs/en/agents-and-tools/tool-use/programmatic-tool-calling?sdk=http) to learn more about programmatic tool calling.

                    - `type: "encrypted_code_execution_result"`

                      default: encrypted_code_execution_result

                    - `content: array of BetaCodeExecutionOutputBlock`

                      - `type: "code_execution_output"`

                        default: code_execution_output

                      - `file_id: string`

                    - `encrypted_stdout: string`

                    - `return_code: number`

                    - `stderr: string`

                - `tool_use_id: string`

                  pattern: ^srvtoolu_[a-zA-Z0-9_]+$

              - `BetaBashCodeExecutionToolResultBlock object`

                - `type: "bash_code_execution_tool_result"`

                  default: bash_code_execution_tool_result

                - `content: BetaBashCodeExecutionToolResultErrorObject or BetaBashCodeExecutionResultBlock`

                  - `BetaBashCodeExecutionToolResultErrorObject object`

                    - `type: "bash_code_execution_tool_result_error"`

                      default: bash_code_execution_tool_result_error

                    - `error_code: "invalid_tool_input" or "unavailable" or "too_many_requests" or 2 more`

                      - `"invalid_tool_input"`

                      - `"unavailable"`

                      - `"too_many_requests"`

                      - `"execution_time_exceeded"`

                      - `"output_file_too_large"`

                  - `BetaBashCodeExecutionResultBlock object`

                    - `type: "bash_code_execution_result"`

                      default: bash_code_execution_result

                    - `content: array of BetaBashCodeExecutionOutputBlock`

                      - `type: "bash_code_execution_output"`

                        default: bash_code_execution_output

                      - `file_id: string`

                    - `return_code: number`

                    - `stderr: string`

                    - `stdout: string`

                - `tool_use_id: string`

                  pattern: ^srvtoolu_[a-zA-Z0-9_]+$

              - `BetaTextEditorCodeExecutionToolResultBlock object`

                - `type: "text_editor_code_execution_tool_result"`

                  default: text_editor_code_execution_tool_result

                - `content: BetaTextEditorCodeExecutionToolResultErrorObject or BetaTextEditorCodeExecutionViewResultBlock or BetaTextEditorCodeExecutionCreateResultBlock or BetaTextEditorCodeExecutionStrReplaceResultBlock`

                  - `BetaTextEditorCodeExecutionToolResultErrorObject object`

                    - `type: "text_editor_code_execution_tool_result_error"`

                      default: text_editor_code_execution_tool_result_error

                    - `error_code: "invalid_tool_input" or "unavailable" or "too_many_requests" or 2 more`

                      - `"invalid_tool_input"`

                      - `"unavailable"`

                      - `"too_many_requests"`

                      - `"execution_time_exceeded"`

                      - `"file_not_found"`

                    - `error_message: string or null`

                  - `BetaTextEditorCodeExecutionViewResultBlock object`

                    - `type: "text_editor_code_execution_view_result"`

                      default: text_editor_code_execution_view_result

                    - `content: string`

                    - `file_type: "text" or "image" or "pdf"`

                      - `"text"`

                      - `"image"`

                      - `"pdf"`

                    - `num_lines: number or null`

                    - `start_line: number or null`

                    - `total_lines: number or null`

                  - `BetaTextEditorCodeExecutionCreateResultBlock object`

                    - `type: "text_editor_code_execution_create_result"`

                      default: text_editor_code_execution_create_result

                    - `is_file_update: boolean`

                  - `BetaTextEditorCodeExecutionStrReplaceResultBlock object`

                    - `type: "text_editor_code_execution_str_replace_result"`

                      default: text_editor_code_execution_str_replace_result

                    - `lines: array of string or null`

                    - `new_lines: number or null`

                    - `new_start: number or null`

                    - `old_lines: number or null`

                    - `old_start: number or null`

                - `tool_use_id: string`

                  pattern: ^srvtoolu_[a-zA-Z0-9_]+$

              - `BetaToolSearchToolResultBlock object`

                - `type: "tool_search_tool_result"`

                  default: tool_search_tool_result

                - `content: BetaToolSearchToolResultErrorObject or BetaToolSearchToolSearchResultBlock`

                  - `BetaToolSearchToolResultErrorObject object`

                    - `type: "tool_search_tool_result_error"`

                      default: tool_search_tool_result_error

                    - `error_code: "invalid_tool_input" or "unavailable" or "too_many_requests" or "execution_time_exceeded"`

                      - `"invalid_tool_input"`

                      - `"unavailable"`

                      - `"too_many_requests"`

                      - `"execution_time_exceeded"`

                    - `error_message: string or null`

                  - `BetaToolSearchToolSearchResultBlock object`

                    - `type: "tool_search_tool_search_result"`

                      default: tool_search_tool_search_result

                    - `tool_references: array of BetaToolReferenceBlock`

                      - `type: "tool_reference"`

                        default: tool_reference

                      - `tool_name: string`

                        minLength: 1, maxLength: 256, pattern: ^[a-zA-Z0-9_-]{1,256}$

                - `tool_use_id: string`

                  pattern: ^srvtoolu_[a-zA-Z0-9_]+$

              - `BetaMCPToolUseBlock object`

                - `type: "mcp_tool_use"`

                  default: mcp_tool_use

                - `id: string`

                  pattern: ^[a-zA-Z0-9_-]+$

                - `input: map[unknown]`

                - `name: string`

                  The name of the MCP tool

                - `server_name: string`

                  The name of the MCP server

              - `BetaMCPToolResultBlock object`

                - `type: "mcp_tool_result"`

                  default: mcp_tool_result

                - `content: string or array of BetaMCPToolResultContent`

                  - `string`

                  - `BetaMCPToolResultBlockContent = array of BetaMCPToolResultContent`

                    - `BetaTextBlock object`

                    - `BetaMCPToolResultImageBlock object`

                      An image that an MCP tool returned. A `text` block takes the place of an image that is left out.

                      - `type: "image"`

                        default: image

                      - `source: BetaBase64ImageSource`

                        The image's media type and base64 data.

                        - `BetaBase64ImageSource object`

                          - `type: "base64"`

                          - `data: string`

                            format: byte

                          - `media_type: "image/jpeg" or "image/png" or "image/gif" or "image/webp"`

                            - `"image/jpeg"`

                            - `"image/png"`

                            - `"image/gif"`

                            - `"image/webp"`

                - `is_error: boolean`

                  default: false

                - `tool_use_id: string`

                  pattern: ^[a-zA-Z0-9_-]+$

              - `BetaContainerUploadBlock object`

                Response model for a file uploaded to the container.

                - `type: "container_upload"`

                  default: container_upload

                - `file_id: string`

              - `BetaCompactionBlock object`

                A summary that stands in for the messages it summarizes.

                A block that carries a `signature` (the compact-2026-09-04 beta) never has
                null content. A block without a `signature` has null content when no
                summary was produced. A block with null content can be sent back as
                returned, and the server ignores it.

                - `type: "compaction"`

                  default: compaction

                - `content: string or null`

                  The summary text, or null when no summary was produced. Never null on a block that carries a `signature`.

                - `encrypted_content: string or null`

                  Opaque metadata from prior compaction, to be round-tripped verbatim

                - `signature: optional string or null`

                  Signature over the summary, to be sent back with the block verbatim

                - `tool_changes: optional array of BetaResponseToolAdditionBlock or BetaResponseToolRemovalBlock or null`

                  Under compact-2026-09-04, the `tool_addition` and `tool_removal` blocks that take the request's `tools` to the tool set in effect when the summarized messages end. Absent, never `[]`, when those messages held no tool block or the server did not record the changes. The request's `tools` then apply after the summary, and a caller that still needs the changes sends them itself in a `role: "system"` message after the block. Send the block back unchanged. `null` and `[]` sent back mean absent.

                  - `BetaResponseToolAdditionBlock object`

                    An entry of a `compaction` block's `tool_changes`: a tool the
                    compacted range made available, as a reference to a `tools` entry or
                    MCP toolset, or as the tool definition in effect at the end of the
                    range, by value. Send it back unchanged.

                    - `type: "tool_addition"`

                      default: tool_addition

                    - `tool: BetaResponseToolChangeToolReference or BetaResponseToolChangeMCPToolReference or BetaResponseToolChangeMCPToolsetReference or BetaToolChangeToolDefinition`

                      The tool made available: a reference to a `tools` entry or MCP toolset, or a `tool_definition` carrying the definition by value.

                      - `BetaResponseToolChangeToolReference object`

                        Reference to a single tool, by the name the model uses to call it, as
                        a `compaction` block's `tool_changes` entry reports it: a tool
                        declared in `tools` or defined by an earlier `tool_addition` block.
                        Send it back unchanged with the block.

                        - `type: "tool_reference"`

                          default: tool_reference

                        - `name: string`

                      - `BetaResponseToolChangeMCPToolReference object`

                        Reference to a single MCP tool, by its server and its name on that
                        server, as a `compaction` block's `tool_changes` entry reports it.
                        Send it back unchanged with the block.

                        - `type: "mcp_tool_reference"`

                          default: mcp_tool_reference

                        - `name: string`

                        - `server_name: string`

                      - `BetaResponseToolChangeMCPToolsetReference object`

                        Reference to every tool in the named MCP server's toolset, as a
                        `compaction` block's `tool_changes` entry reports it. Send it back
                        unchanged with the block.

                        - `type: "mcp_toolset_reference"`

                          default: mcp_toolset_reference

                        - `server_name: string`

                      - `BetaToolChangeToolDefinition object`

                        A tool defined by value, as a `compaction` block's `tool_changes` entry
                        reports it: `definition` is the tool's definition as it was sent, in the
                        form of a `tools` entry, without `cache_control`. Send it back unchanged
                        with the block.

                        - `type: "tool_definition"`

                          default: tool_definition

                        - `definition: BetaResponseToolUnion`

                          - `BetaResponseTool object`

                            A custom tool definition, as sent.

                            - `type: optional "custom" or null`

                            - `input_schema: BetaResponseToolInputSchema`

                              [JSON schema](https://json-schema.org/draft/2020-12) for this tool's input.

                              This defines the shape of the `input` that your tool accepts and that the model will produce.

                              - `type: "object"`

                              - `properties: optional map[unknown] or null`

                              - `required: optional array of string or null`

                            - `name: string`

                              Name of the tool.

                              This is how the tool will be called by the model and in `tool_use` blocks.

                              minLength: 1, maxLength: 128, pattern: ^[a-zA-Z0-9_-]{1,128}$

                            - `allowed_callers: optional array of "direct" or "code_execution_20250825" or "code_execution_20260120" or "code_execution_20260521"`

                              - `"direct"`

                              - `"code_execution_20250825"`

                              - `"code_execution_20260120"`

                              - `"code_execution_20260521"`

                            - `defer_loading: optional boolean`

                              If true, tool will not be included in initial system prompt. Only loaded when returned via tool_reference from tool search.

                            - `description: optional string`

                              Description of what this tool does.

                              Tool descriptions should be as detailed as possible. The more information that the model has about what the tool is and how to use it, the better it will perform. You can use natural language descriptions to reinforce important aspects of the tool input JSON schema.

                            - `eager_input_streaming: optional boolean or null`

                              Enable eager input streaming for this tool. When true, tool input parameters will be streamed incrementally as they are generated, and types will be inferred on-the-fly rather than buffering the full JSON output. When false, streaming is disabled for this tool even if the fine-grained-tool-streaming beta is active. When null (default), uses the default behavior based on beta headers.

                            - `input_examples: optional array of map[unknown]`

                            - `strict: optional boolean`

                              When true, guarantees schema validation on tool names and inputs

                          - `BetaToolBash20241022 object`

                            - `type: "bash_20241022"`

                            - `name: "bash"`

                              Name of the tool.

                              This is how the tool will be called by the model and in `tool_use` blocks.

                            - `allowed_callers: optional array of "direct" or "code_execution_20250825" or "code_execution_20260120" or "code_execution_20260521"`

                              - `"direct"`

                              - `"code_execution_20250825"`

                              - `"code_execution_20260120"`

                              - `"code_execution_20260521"`

                            - `cache_control: optional BetaCacheControlEphemeral or null`

                              Create a cache control breakpoint at this content block.

                              - `type: "ephemeral"`

                              - `ttl: optional "5m" or "1h"`

                                The time-to-live for the cache control breakpoint.

                                This may be one the following values:

                                - `5m`: 5 minutes
                                - `1h`: 1 hour

                                Defaults to `5m`. See [prompt caching pricing](https://platform.claude.com/docs/en/build-with-claude/prompt-caching?sdk=http) for details.

                                - `"5m"`

                                - `"1h"`

                            - `defer_loading: optional boolean`

                              If true, tool will not be included in initial system prompt. Only loaded when returned via tool_reference from tool search.

                            - `input_examples: optional array of map[unknown]`

                            - `strict: optional boolean`

                              When true, guarantees schema validation on tool names and inputs

                          - `BetaToolBash20250124 object`

                            - `type: "bash_20250124"`

                            - `name: "bash"`

                              Name of the tool.

                              This is how the tool will be called by the model and in `tool_use` blocks.

                            - `allowed_callers: optional array of "direct" or "code_execution_20250825" or "code_execution_20260120" or "code_execution_20260521"`

                              - `"direct"`

                              - `"code_execution_20250825"`

                              - `"code_execution_20260120"`

                              - `"code_execution_20260521"`

                            - `cache_control: optional BetaCacheControlEphemeral or null`

                              Create a cache control breakpoint at this content block.

                            - `defer_loading: optional boolean`

                              If true, tool will not be included in initial system prompt. Only loaded when returned via tool_reference from tool search.

                            - `input_examples: optional array of map[unknown]`

                            - `strict: optional boolean`

                              When true, guarantees schema validation on tool names and inputs

                          - `BetaCodeExecutionTool20250522 object`

                            - `type: "code_execution_20250522"`

                            - `name: "code_execution"`

                              Name of the tool.

                              This is how the tool will be called by the model and in `tool_use` blocks.

                            - `allowed_callers: optional array of "direct" or "code_execution_20250825" or "code_execution_20260120" or "code_execution_20260521"`

                              - `"direct"`

                              - `"code_execution_20250825"`

                              - `"code_execution_20260120"`

                              - `"code_execution_20260521"`

                            - `cache_control: optional BetaCacheControlEphemeral or null`

                              Create a cache control breakpoint at this content block.

                            - `defer_loading: optional boolean`

                              If true, tool will not be included in initial system prompt. Only loaded when returned via tool_reference from tool search.

                            - `strict: optional boolean`

                              When true, guarantees schema validation on tool names and inputs

                          - `BetaCodeExecutionTool20250825 object`

                            - `type: "code_execution_20250825"`

                            - `name: "code_execution"`

                              Name of the tool.

                              This is how the tool will be called by the model and in `tool_use` blocks.

                            - `allowed_callers: optional array of "direct" or "code_execution_20250825" or "code_execution_20260120" or "code_execution_20260521"`

                              - `"direct"`

                              - `"code_execution_20250825"`

                              - `"code_execution_20260120"`

                              - `"code_execution_20260521"`

                            - `cache_control: optional BetaCacheControlEphemeral or null`

                              Create a cache control breakpoint at this content block.

                            - `defer_loading: optional boolean`

                              If true, tool will not be included in initial system prompt. Only loaded when returned via tool_reference from tool search.

                            - `strict: optional boolean`

                              When true, guarantees schema validation on tool names and inputs

                          - `BetaCodeExecutionTool20260120 object`

                            A `tools` entry for the code execution tool, version `code_execution_20260120`. It adds REPL state persistence to version `code_execution_20250825`.

                            REPL state persistence applies with programmatic tool calling. With it, the Python interpreter state, such as variable bindings, persists across requests that reuse the container.

                            See the [code execution tool guide](https://platform.claude.com/docs/en/agents-and-tools/tool-use/code-execution-tool?sdk=http#tool-versions) to learn what each tool version adds.

                            - `type: "code_execution_20260120"`

                            - `name: "code_execution"`

                              Name of the tool.

                              This is how the tool will be called by the model and in `tool_use` blocks.

                            - `allowed_callers: optional array of "direct" or "code_execution_20250825" or "code_execution_20260120" or "code_execution_20260521"`

                              - `"direct"`

                              - `"code_execution_20250825"`

                              - `"code_execution_20260120"`

                              - `"code_execution_20260521"`

                            - `cache_control: optional BetaCacheControlEphemeral or null`

                              Create a cache control breakpoint at this content block.

                            - `defer_loading: optional boolean`

                              If true, tool will not be included in initial system prompt. Only loaded when returned via tool_reference from tool search.

                            - `strict: optional boolean`

                              When true, guarantees schema validation on tool names and inputs

                          - `BetaCodeExecutionTool20260521 object`

                            Code execution tool with REPL state persistence.

                            - `type: "code_execution_20260521"`

                            - `name: "code_execution"`

                              Name of the tool.

                              This is how the tool will be called by the model and in `tool_use` blocks.

                            - `allowed_callers: optional array of "direct" or "code_execution_20250825" or "code_execution_20260120" or "code_execution_20260521"`

                              - `"direct"`

                              - `"code_execution_20250825"`

                              - `"code_execution_20260120"`

                              - `"code_execution_20260521"`

                            - `cache_control: optional BetaCacheControlEphemeral or null`

                              Create a cache control breakpoint at this content block.

                            - `defer_loading: optional boolean`

                              If true, tool will not be included in initial system prompt. Only loaded when returned via tool_reference from tool search.

                            - `strict: optional boolean`

                              When true, guarantees schema validation on tool names and inputs

                          - `BetaBrowserToolset20260801 object`

                            The browser toolset: a single `tools[]` entry (carrying no
                            `name`) that declares the browser tool family. The model is served
                            the family's tool with any members disabled via `configs` removed
                            from its schema.

                            - `type: "browser_toolset_20260801"`

                            - `cache_control: optional BetaCacheControlEphemeral or null`

                              Create a cache control breakpoint at this content block.

                            - `configs: optional BetaBrowserToolsetConfigs or null`

                              Sparse per-member overrides, keyed by member name. Absent, null, and {} are equivalent; a member's defaults apply wherever its key is absent.

                              - `type: optional BetaBrowserTypeConfig or null`

                                `type`'s config overrides.

                                - `defer_loading: optional boolean or null`

                                  Defer loading for this member. Must resolve to the same value on every enabled member of the toolset.

                                - `enabled: optional boolean or null`

                                  Whether this member is offered to the model. Default is per member, per the toolset's documentation. A member whose enabled resolves false is withheld from the served schema.

                              - `close_tab: optional BetaBrowserCloseTabConfig or null`

                                `close_tab`'s config overrides.

                                - `defer_loading: optional boolean or null`

                                  Defer loading for this member. Must resolve to the same value on every enabled member of the toolset.

                                - `enabled: optional boolean or null`

                                  Whether this member is offered to the model. Default is per member, per the toolset's documentation. A member whose enabled resolves false is withheld from the served schema.

                              - `double_click: optional BetaBrowserDoubleClickConfig or null`

                                `double_click`'s config overrides.

                                - `defer_loading: optional boolean or null`

                                  Defer loading for this member. Must resolve to the same value on every enabled member of the toolset.

                                - `enabled: optional boolean or null`

                                  Whether this member is offered to the model. Default is per member, per the toolset's documentation. A member whose enabled resolves false is withheld from the served schema.

                              - `file_upload: optional BetaBrowserFileUploadConfig or null`

                                `file_upload`'s config overrides.

                                - `defer_loading: optional boolean or null`

                                  Defer loading for this member. Must resolve to the same value on every enabled member of the toolset.

                                - `enabled: optional boolean or null`

                                  Whether this member is offered to the model. Default is per member, per the toolset's documentation. A member whose enabled resolves false is withheld from the served schema.

                              - `find: optional BetaBrowserFindConfig or null`

                                `find`'s config overrides.

                                - `defer_loading: optional boolean or null`

                                  Defer loading for this member. Must resolve to the same value on every enabled member of the toolset.

                                - `enabled: optional boolean or null`

                                  Whether this member is offered to the model. Default is per member, per the toolset's documentation. A member whose enabled resolves false is withheld from the served schema.

                              - `form_input: optional BetaBrowserFormInputConfig or null`

                                `form_input`'s config overrides.

                                - `defer_loading: optional boolean or null`

                                  Defer loading for this member. Must resolve to the same value on every enabled member of the toolset.

                                - `enabled: optional boolean or null`

                                  Whether this member is offered to the model. Default is per member, per the toolset's documentation. A member whose enabled resolves false is withheld from the served schema.

                              - `get_page_text: optional BetaBrowserGetPageTextConfig or null`

                                `get_page_text`'s config overrides.

                                - `defer_loading: optional boolean or null`

                                  Defer loading for this member. Must resolve to the same value on every enabled member of the toolset.

                                - `enabled: optional boolean or null`

                                  Whether this member is offered to the model. Default is per member, per the toolset's documentation. A member whose enabled resolves false is withheld from the served schema.

                              - `hold_key: optional BetaBrowserHoldKeyConfig or null`

                                `hold_key`'s config overrides.

                                - `defer_loading: optional boolean or null`

                                  Defer loading for this member. Must resolve to the same value on every enabled member of the toolset.

                                - `enabled: optional boolean or null`

                                  Whether this member is offered to the model. Default is per member, per the toolset's documentation. A member whose enabled resolves false is withheld from the served schema.

                              - `hover: optional BetaBrowserHoverConfig or null`

                                `hover`'s config overrides.

                                - `defer_loading: optional boolean or null`

                                  Defer loading for this member. Must resolve to the same value on every enabled member of the toolset.

                                - `enabled: optional boolean or null`

                                  Whether this member is offered to the model. Default is per member, per the toolset's documentation. A member whose enabled resolves false is withheld from the served schema.

                              - `javascript_exec: optional BetaBrowserJavaScriptExecConfig or null`

                                `javascript_exec`'s config overrides.

                                - `defer_loading: optional boolean or null`

                                  Defer loading for this member. Must resolve to the same value on every enabled member of the toolset.

                                - `enabled: optional boolean or null`

                                  Whether this member is offered to the model. Default is per member, per the toolset's documentation. A member whose enabled resolves false is withheld from the served schema.

                              - `key: optional BetaBrowserKeyConfig or null`

                                `key`'s config overrides.

                                - `defer_loading: optional boolean or null`

                                  Defer loading for this member. Must resolve to the same value on every enabled member of the toolset.

                                - `enabled: optional boolean or null`

                                  Whether this member is offered to the model. Default is per member, per the toolset's documentation. A member whose enabled resolves false is withheld from the served schema.

                              - `left_click: optional BetaBrowserLeftClickConfig or null`

                                `left_click`'s config overrides.

                                - `defer_loading: optional boolean or null`

                                  Defer loading for this member. Must resolve to the same value on every enabled member of the toolset.

                                - `enabled: optional boolean or null`

                                  Whether this member is offered to the model. Default is per member, per the toolset's documentation. A member whose enabled resolves false is withheld from the served schema.

                              - `left_click_drag: optional BetaBrowserLeftClickDragConfig or null`

                                `left_click_drag`'s config overrides.

                                - `defer_loading: optional boolean or null`

                                  Defer loading for this member. Must resolve to the same value on every enabled member of the toolset.

                                - `enabled: optional boolean or null`

                                  Whether this member is offered to the model. Default is per member, per the toolset's documentation. A member whose enabled resolves false is withheld from the served schema.

                              - `left_mouse_down: optional BetaBrowserLeftMouseDownConfig or null`

                                `left_mouse_down`'s config overrides.

                                - `defer_loading: optional boolean or null`

                                  Defer loading for this member. Must resolve to the same value on every enabled member of the toolset.

                                - `enabled: optional boolean or null`

                                  Whether this member is offered to the model. Default is per member, per the toolset's documentation. A member whose enabled resolves false is withheld from the served schema.

                              - `left_mouse_up: optional BetaBrowserLeftMouseUpConfig or null`

                                `left_mouse_up`'s config overrides.

                                - `defer_loading: optional boolean or null`

                                  Defer loading for this member. Must resolve to the same value on every enabled member of the toolset.

                                - `enabled: optional boolean or null`

                                  Whether this member is offered to the model. Default is per member, per the toolset's documentation. A member whose enabled resolves false is withheld from the served schema.

                              - `list_tabs: optional BetaBrowserListTabsConfig or null`

                                `list_tabs`'s config overrides.

                                - `defer_loading: optional boolean or null`

                                  Defer loading for this member. Must resolve to the same value on every enabled member of the toolset.

                                - `enabled: optional boolean or null`

                                  Whether this member is offered to the model. Default is per member, per the toolset's documentation. A member whose enabled resolves false is withheld from the served schema.

                              - `middle_click: optional BetaBrowserMiddleClickConfig or null`

                                `middle_click`'s config overrides.

                                - `defer_loading: optional boolean or null`

                                  Defer loading for this member. Must resolve to the same value on every enabled member of the toolset.

                                - `enabled: optional boolean or null`

                                  Whether this member is offered to the model. Default is per member, per the toolset's documentation. A member whose enabled resolves false is withheld from the served schema.

                              - `mouse_move: optional BetaBrowserMouseMoveConfig or null`

                                `mouse_move`'s config overrides.

                                - `defer_loading: optional boolean or null`

                                  Defer loading for this member. Must resolve to the same value on every enabled member of the toolset.

                                - `enabled: optional boolean or null`

                                  Whether this member is offered to the model. Default is per member, per the toolset's documentation. A member whose enabled resolves false is withheld from the served schema.

                              - `navigate: optional BetaBrowserNavigateConfig or null`

                                `navigate`'s config overrides.

                                - `defer_loading: optional boolean or null`

                                  Defer loading for this member. Must resolve to the same value on every enabled member of the toolset.

                                - `enabled: optional boolean or null`

                                  Whether this member is offered to the model. Default is per member, per the toolset's documentation. A member whose enabled resolves false is withheld from the served schema.

                              - `new_tab: optional BetaBrowserNewTabConfig or null`

                                `new_tab`'s config overrides.

                                - `defer_loading: optional boolean or null`

                                  Defer loading for this member. Must resolve to the same value on every enabled member of the toolset.

                                - `enabled: optional boolean or null`

                                  Whether this member is offered to the model. Default is per member, per the toolset's documentation. A member whose enabled resolves false is withheld from the served schema.

                              - `read_console: optional BetaBrowserReadConsoleConfig or null`

                                `read_console`'s config overrides.

                                - `defer_loading: optional boolean or null`

                                  Defer loading for this member. Must resolve to the same value on every enabled member of the toolset.

                                - `enabled: optional boolean or null`

                                  Whether this member is offered to the model. Default is per member, per the toolset's documentation. A member whose enabled resolves false is withheld from the served schema.

                              - `read_network: optional BetaBrowserReadNetworkConfig or null`

                                `read_network`'s config overrides.

                                - `defer_loading: optional boolean or null`

                                  Defer loading for this member. Must resolve to the same value on every enabled member of the toolset.

                                - `enabled: optional boolean or null`

                                  Whether this member is offered to the model. Default is per member, per the toolset's documentation. A member whose enabled resolves false is withheld from the served schema.

                              - `read_page: optional BetaBrowserReadPageConfig or null`

                                `read_page`'s config overrides.

                                - `defer_loading: optional boolean or null`

                                  Defer loading for this member. Must resolve to the same value on every enabled member of the toolset.

                                - `enabled: optional boolean or null`

                                  Whether this member is offered to the model. Default is per member, per the toolset's documentation. A member whose enabled resolves false is withheld from the served schema.

                              - `right_click: optional BetaBrowserRightClickConfig or null`

                                `right_click`'s config overrides.

                                - `defer_loading: optional boolean or null`

                                  Defer loading for this member. Must resolve to the same value on every enabled member of the toolset.

                                - `enabled: optional boolean or null`

                                  Whether this member is offered to the model. Default is per member, per the toolset's documentation. A member whose enabled resolves false is withheld from the served schema.

                              - `screenshot: optional BetaBrowserScreenshotConfig or null`

                                `screenshot`'s config overrides.

                                - `defer_loading: optional boolean or null`

                                  Defer loading for this member. Must resolve to the same value on every enabled member of the toolset.

                                - `enabled: optional boolean or null`

                                  Whether this member is offered to the model. Default is per member, per the toolset's documentation. A member whose enabled resolves false is withheld from the served schema.

                              - `scroll: optional BetaBrowserScrollConfig or null`

                                `scroll`'s config overrides.

                                - `defer_loading: optional boolean or null`

                                  Defer loading for this member. Must resolve to the same value on every enabled member of the toolset.

                                - `enabled: optional boolean or null`

                                  Whether this member is offered to the model. Default is per member, per the toolset's documentation. A member whose enabled resolves false is withheld from the served schema.

                              - `scroll_to: optional BetaBrowserScrollToConfig or null`

                                `scroll_to`'s config overrides.

                                - `defer_loading: optional boolean or null`

                                  Defer loading for this member. Must resolve to the same value on every enabled member of the toolset.

                                - `enabled: optional boolean or null`

                                  Whether this member is offered to the model. Default is per member, per the toolset's documentation. A member whose enabled resolves false is withheld from the served schema.

                              - `switch_tab: optional BetaBrowserSwitchTabConfig or null`

                                `switch_tab`'s config overrides.

                                - `defer_loading: optional boolean or null`

                                  Defer loading for this member. Must resolve to the same value on every enabled member of the toolset.

                                - `enabled: optional boolean or null`

                                  Whether this member is offered to the model. Default is per member, per the toolset's documentation. A member whose enabled resolves false is withheld from the served schema.

                              - `triple_click: optional BetaBrowserTripleClickConfig or null`

                                `triple_click`'s config overrides.

                                - `defer_loading: optional boolean or null`

                                  Defer loading for this member. Must resolve to the same value on every enabled member of the toolset.

                                - `enabled: optional boolean or null`

                                  Whether this member is offered to the model. Default is per member, per the toolset's documentation. A member whose enabled resolves false is withheld from the served schema.

                              - `wait: optional BetaBrowserWaitConfig or null`

                                `wait`'s config overrides.

                                - `defer_loading: optional boolean or null`

                                  Defer loading for this member. Must resolve to the same value on every enabled member of the toolset.

                                - `enabled: optional boolean or null`

                                  Whether this member is offered to the model. Default is per member, per the toolset's documentation. A member whose enabled resolves false is withheld from the served schema.

                              - `zoom: optional BetaBrowserZoomConfig or null`

                                `zoom`'s config overrides.

                                - `defer_loading: optional boolean or null`

                                  Defer loading for this member. Must resolve to the same value on every enabled member of the toolset.

                                - `enabled: optional boolean or null`

                                  Whether this member is offered to the model. Default is per member, per the toolset's documentation. A member whose enabled resolves false is withheld from the served schema.

                          - `BetaToolComputerUse20241022 object`

                            - `type: "computer_20241022"`

                            - `display_height_px: number`

                              The height of the display in pixels.

                              minimum: 1

                            - `display_width_px: number`

                              The width of the display in pixels.

                              minimum: 1

                            - `name: "computer"`

                              Name of the tool.

                              This is how the tool will be called by the model and in `tool_use` blocks.

                            - `allowed_callers: optional array of "direct" or "code_execution_20250825" or "code_execution_20260120" or "code_execution_20260521"`

                              - `"direct"`

                              - `"code_execution_20250825"`

                              - `"code_execution_20260120"`

                              - `"code_execution_20260521"`

                            - `cache_control: optional BetaCacheControlEphemeral or null`

                              Create a cache control breakpoint at this content block.

                            - `defer_loading: optional boolean`

                              If true, tool will not be included in initial system prompt. Only loaded when returned via tool_reference from tool search.

                            - `display_number: optional number or null`

                              The X11 display number (e.g. 0, 1) for the display.

                              minimum: 0

                            - `input_examples: optional array of map[unknown]`

                            - `strict: optional boolean`

                              When true, guarantees schema validation on tool names and inputs

                          - `BetaMemoryTool20250818 object`

                            - `type: "memory_20250818"`

                            - `name: "memory"`

                              Name of the tool.

                              This is how the tool will be called by the model and in `tool_use` blocks.

                            - `allowed_callers: optional array of "direct" or "code_execution_20250825" or "code_execution_20260120" or "code_execution_20260521"`

                              - `"direct"`

                              - `"code_execution_20250825"`

                              - `"code_execution_20260120"`

                              - `"code_execution_20260521"`

                            - `cache_control: optional BetaCacheControlEphemeral or null`

                              Create a cache control breakpoint at this content block.

                            - `defer_loading: optional boolean`

                              If true, tool will not be included in initial system prompt. Only loaded when returned via tool_reference from tool search.

                            - `input_examples: optional array of map[unknown]`

                            - `strict: optional boolean`

                              When true, guarantees schema validation on tool names and inputs

                          - `BetaToolComputerUse20250124 object`

                            - `type: "computer_20250124"`

                            - `display_height_px: number`

                              The height of the display in pixels.

                              minimum: 1

                            - `display_width_px: number`

                              The width of the display in pixels.

                              minimum: 1

                            - `name: "computer"`

                              Name of the tool.

                              This is how the tool will be called by the model and in `tool_use` blocks.

                            - `allowed_callers: optional array of "direct" or "code_execution_20250825" or "code_execution_20260120" or "code_execution_20260521"`

                              - `"direct"`

                              - `"code_execution_20250825"`

                              - `"code_execution_20260120"`

                              - `"code_execution_20260521"`

                            - `cache_control: optional BetaCacheControlEphemeral or null`

                              Create a cache control breakpoint at this content block.

                            - `defer_loading: optional boolean`

                              If true, tool will not be included in initial system prompt. Only loaded when returned via tool_reference from tool search.

                            - `display_number: optional number or null`

                              The X11 display number (e.g. 0, 1) for the display.

                              minimum: 0

                            - `input_examples: optional array of map[unknown]`

                            - `strict: optional boolean`

                              When true, guarantees schema validation on tool names and inputs

                          - `BetaToolTextEditor20241022 object`

                            - `type: "text_editor_20241022"`

                            - `name: "str_replace_editor"`

                              Name of the tool.

                              This is how the tool will be called by the model and in `tool_use` blocks.

                            - `allowed_callers: optional array of "direct" or "code_execution_20250825" or "code_execution_20260120" or "code_execution_20260521"`

                              - `"direct"`

                              - `"code_execution_20250825"`

                              - `"code_execution_20260120"`

                              - `"code_execution_20260521"`

                            - `cache_control: optional BetaCacheControlEphemeral or null`

                              Create a cache control breakpoint at this content block.

                            - `defer_loading: optional boolean`

                              If true, tool will not be included in initial system prompt. Only loaded when returned via tool_reference from tool search.

                            - `input_examples: optional array of map[unknown]`

                            - `strict: optional boolean`

                              When true, guarantees schema validation on tool names and inputs

                          - `BetaToolComputerUse20251124 object`

                            - `type: "computer_20251124"`

                            - `display_height_px: number`

                              The height of the display in pixels.

                              minimum: 1

                            - `display_width_px: number`

                              The width of the display in pixels.

                              minimum: 1

                            - `name: "computer"`

                              Name of the tool.

                              This is how the tool will be called by the model and in `tool_use` blocks.

                            - `allowed_callers: optional array of "direct" or "code_execution_20250825" or "code_execution_20260120" or "code_execution_20260521"`

                              - `"direct"`

                              - `"code_execution_20250825"`

                              - `"code_execution_20260120"`

                              - `"code_execution_20260521"`

                            - `cache_control: optional BetaCacheControlEphemeral or null`

                              Create a cache control breakpoint at this content block.

                            - `defer_loading: optional boolean`

                              If true, tool will not be included in initial system prompt. Only loaded when returned via tool_reference from tool search.

                            - `display_number: optional number or null`

                              The X11 display number (e.g. 0, 1) for the display.

                              minimum: 0

                            - `enable_zoom: optional boolean`

                              Whether to enable an action to take a zoomed-in screenshot of the screen.

                            - `input_examples: optional array of map[unknown]`

                            - `strict: optional boolean`

                              When true, guarantees schema validation on tool names and inputs

                          - `BetaComputerToolset20260801 object`

                            The computer toolset: a single `tools[]` entry (carrying no
                            `name`) that declares the computer tool family. The model is
                            served the family's tool with any members disabled via `configs`
                            removed from its schema. Every member is enabled by default, zoom
                            included. The single-tool options `display_number` and
                            `enable_zoom` are not fields of a toolset entry — it carries only
                            `type`, `configs`, and `cache_control`; zoom is controlled
                            via `configs.zoom.enabled`.

                            - `type: "computer_toolset_20260801"`

                            - `cache_control: optional BetaCacheControlEphemeral or null`

                              Create a cache control breakpoint at this content block.

                            - `configs: optional BetaComputerToolsetConfigs or null`

                              Sparse per-member overrides, keyed by member name. Absent, null, and {} are equivalent; a member's defaults apply wherever its key is absent.

                              - `type: optional BetaComputerTypeConfig or null`

                                `type`'s config overrides.

                                - `defer_loading: optional boolean or null`

                                  Defer loading for this member. Must resolve to the same value on every enabled member of the toolset.

                                - `enabled: optional boolean or null`

                                  Whether this member is offered to the model. Default is per member, per the toolset's documentation. A member whose enabled resolves false is withheld from the served schema.

                              - `cursor_position: optional BetaComputerCursorPositionConfig or null`

                                `cursor_position`'s config overrides.

                                - `defer_loading: optional boolean or null`

                                  Defer loading for this member. Must resolve to the same value on every enabled member of the toolset.

                                - `enabled: optional boolean or null`

                                  Whether this member is offered to the model. Default is per member, per the toolset's documentation. A member whose enabled resolves false is withheld from the served schema.

                              - `double_click: optional BetaComputerDoubleClickConfig or null`

                                `double_click`'s config overrides.

                                - `defer_loading: optional boolean or null`

                                  Defer loading for this member. Must resolve to the same value on every enabled member of the toolset.

                                - `enabled: optional boolean or null`

                                  Whether this member is offered to the model. Default is per member, per the toolset's documentation. A member whose enabled resolves false is withheld from the served schema.

                              - `hold_key: optional BetaComputerHoldKeyConfig or null`

                                `hold_key`'s config overrides.

                                - `defer_loading: optional boolean or null`

                                  Defer loading for this member. Must resolve to the same value on every enabled member of the toolset.

                                - `enabled: optional boolean or null`

                                  Whether this member is offered to the model. Default is per member, per the toolset's documentation. A member whose enabled resolves false is withheld from the served schema.

                              - `key: optional BetaComputerKeyConfig or null`

                                `key`'s config overrides.

                                - `defer_loading: optional boolean or null`

                                  Defer loading for this member. Must resolve to the same value on every enabled member of the toolset.

                                - `enabled: optional boolean or null`

                                  Whether this member is offered to the model. Default is per member, per the toolset's documentation. A member whose enabled resolves false is withheld from the served schema.

                              - `left_click: optional BetaComputerLeftClickConfig or null`

                                `left_click`'s config overrides.

                                - `defer_loading: optional boolean or null`

                                  Defer loading for this member. Must resolve to the same value on every enabled member of the toolset.

                                - `enabled: optional boolean or null`

                                  Whether this member is offered to the model. Default is per member, per the toolset's documentation. A member whose enabled resolves false is withheld from the served schema.

                              - `left_click_drag: optional BetaComputerLeftClickDragConfig or null`

                                `left_click_drag`'s config overrides.

                                - `defer_loading: optional boolean or null`

                                  Defer loading for this member. Must resolve to the same value on every enabled member of the toolset.

                                - `enabled: optional boolean or null`

                                  Whether this member is offered to the model. Default is per member, per the toolset's documentation. A member whose enabled resolves false is withheld from the served schema.

                              - `left_mouse_down: optional BetaComputerLeftMouseDownConfig or null`

                                `left_mouse_down`'s config overrides.

                                - `defer_loading: optional boolean or null`

                                  Defer loading for this member. Must resolve to the same value on every enabled member of the toolset.

                                - `enabled: optional boolean or null`

                                  Whether this member is offered to the model. Default is per member, per the toolset's documentation. A member whose enabled resolves false is withheld from the served schema.

                              - `left_mouse_up: optional BetaComputerLeftMouseUpConfig or null`

                                `left_mouse_up`'s config overrides.

                                - `defer_loading: optional boolean or null`

                                  Defer loading for this member. Must resolve to the same value on every enabled member of the toolset.

                                - `enabled: optional boolean or null`

                                  Whether this member is offered to the model. Default is per member, per the toolset's documentation. A member whose enabled resolves false is withheld from the served schema.

                              - `middle_click: optional BetaComputerMiddleClickConfig or null`

                                `middle_click`'s config overrides.

                                - `defer_loading: optional boolean or null`

                                  Defer loading for this member. Must resolve to the same value on every enabled member of the toolset.

                                - `enabled: optional boolean or null`

                                  Whether this member is offered to the model. Default is per member, per the toolset's documentation. A member whose enabled resolves false is withheld from the served schema.

                              - `mouse_move: optional BetaComputerMouseMoveConfig or null`

                                `mouse_move`'s config overrides.

                                - `defer_loading: optional boolean or null`

                                  Defer loading for this member. Must resolve to the same value on every enabled member of the toolset.

                                - `enabled: optional boolean or null`

                                  Whether this member is offered to the model. Default is per member, per the toolset's documentation. A member whose enabled resolves false is withheld from the served schema.

                              - `right_click: optional BetaComputerRightClickConfig or null`

                                `right_click`'s config overrides.

                                - `defer_loading: optional boolean or null`

                                  Defer loading for this member. Must resolve to the same value on every enabled member of the toolset.

                                - `enabled: optional boolean or null`

                                  Whether this member is offered to the model. Default is per member, per the toolset's documentation. A member whose enabled resolves false is withheld from the served schema.

                              - `screenshot: optional BetaComputerScreenshotConfig or null`

                                `screenshot`'s config overrides.

                                - `defer_loading: optional boolean or null`

                                  Defer loading for this member. Must resolve to the same value on every enabled member of the toolset.

                                - `enabled: optional boolean or null`

                                  Whether this member is offered to the model. Default is per member, per the toolset's documentation. A member whose enabled resolves false is withheld from the served schema.

                              - `scroll: optional BetaComputerScrollConfig or null`

                                `scroll`'s config overrides.

                                - `defer_loading: optional boolean or null`

                                  Defer loading for this member. Must resolve to the same value on every enabled member of the toolset.

                                - `enabled: optional boolean or null`

                                  Whether this member is offered to the model. Default is per member, per the toolset's documentation. A member whose enabled resolves false is withheld from the served schema.

                              - `triple_click: optional BetaComputerTripleClickConfig or null`

                                `triple_click`'s config overrides.

                                - `defer_loading: optional boolean or null`

                                  Defer loading for this member. Must resolve to the same value on every enabled member of the toolset.

                                - `enabled: optional boolean or null`

                                  Whether this member is offered to the model. Default is per member, per the toolset's documentation. A member whose enabled resolves false is withheld from the served schema.

                              - `wait: optional BetaComputerWaitConfig or null`

                                `wait`'s config overrides.

                                - `defer_loading: optional boolean or null`

                                  Defer loading for this member. Must resolve to the same value on every enabled member of the toolset.

                                - `enabled: optional boolean or null`

                                  Whether this member is offered to the model. Default is per member, per the toolset's documentation. A member whose enabled resolves false is withheld from the served schema.

                              - `zoom: optional BetaComputerZoomConfig or null`

                                `zoom`'s config overrides.

                                - `defer_loading: optional boolean or null`

                                  Defer loading for this member. Must resolve to the same value on every enabled member of the toolset.

                                - `enabled: optional boolean or null`

                                  Whether this member is offered to the model. Default is per member, per the toolset's documentation. A member whose enabled resolves false is withheld from the served schema.

                          - `BetaToolTextEditor20250124 object`

                            - `type: "text_editor_20250124"`

                            - `name: "str_replace_editor"`

                              Name of the tool.

                              This is how the tool will be called by the model and in `tool_use` blocks.

                            - `allowed_callers: optional array of "direct" or "code_execution_20250825" or "code_execution_20260120" or "code_execution_20260521"`

                              - `"direct"`

                              - `"code_execution_20250825"`

                              - `"code_execution_20260120"`

                              - `"code_execution_20260521"`

                            - `cache_control: optional BetaCacheControlEphemeral or null`

                              Create a cache control breakpoint at this content block.

                            - `defer_loading: optional boolean`

                              If true, tool will not be included in initial system prompt. Only loaded when returned via tool_reference from tool search.

                            - `input_examples: optional array of map[unknown]`

                            - `strict: optional boolean`

                              When true, guarantees schema validation on tool names and inputs

                          - `BetaToolTextEditor20250429 object`

                            - `type: "text_editor_20250429"`

                            - `name: "str_replace_based_edit_tool"`

                              Name of the tool.

                              This is how the tool will be called by the model and in `tool_use` blocks.

                            - `allowed_callers: optional array of "direct" or "code_execution_20250825" or "code_execution_20260120" or "code_execution_20260521"`

                              - `"direct"`

                              - `"code_execution_20250825"`

                              - `"code_execution_20260120"`

                              - `"code_execution_20260521"`

                            - `cache_control: optional BetaCacheControlEphemeral or null`

                              Create a cache control breakpoint at this content block.

                            - `defer_loading: optional boolean`

                              If true, tool will not be included in initial system prompt. Only loaded when returned via tool_reference from tool search.

                            - `input_examples: optional array of map[unknown]`

                            - `strict: optional boolean`

                              When true, guarantees schema validation on tool names and inputs

                          - `BetaToolTextEditor20250728 object`

                            - `type: "text_editor_20250728"`

                            - `name: "str_replace_based_edit_tool"`

                              Name of the tool.

                              This is how the tool will be called by the model and in `tool_use` blocks.

                            - `allowed_callers: optional array of "direct" or "code_execution_20250825" or "code_execution_20260120" or "code_execution_20260521"`

                              - `"direct"`

                              - `"code_execution_20250825"`

                              - `"code_execution_20260120"`

                              - `"code_execution_20260521"`

                            - `cache_control: optional BetaCacheControlEphemeral or null`

                              Create a cache control breakpoint at this content block.

                            - `defer_loading: optional boolean`

                              If true, tool will not be included in initial system prompt. Only loaded when returned via tool_reference from tool search.

                            - `input_examples: optional array of map[unknown]`

                            - `max_characters: optional number or null`

                              Maximum number of characters to display when viewing a file. If not specified, defaults to displaying the full file.

                              minimum: 1

                            - `strict: optional boolean`

                              When true, guarantees schema validation on tool names and inputs

                          - `BetaWebSearchTool20250305 object`

                            - `type: "web_search_20250305"`

                            - `name: "web_search"`

                              Name of the tool.

                              This is how the tool will be called by the model and in `tool_use` blocks.

                            - `allowed_callers: optional array of "direct" or "code_execution_20250825" or "code_execution_20260120" or "code_execution_20260521"`

                              - `"direct"`

                              - `"code_execution_20250825"`

                              - `"code_execution_20260120"`

                              - `"code_execution_20260521"`

                            - `allowed_domains: optional array of string or null`

                              If provided, only these domains will be included in results. Cannot be used alongside `blocked_domains`.

                            - `blocked_domains: optional array of string or null`

                              If provided, these domains will never appear in results. Cannot be used alongside `allowed_domains`.

                            - `cache_control: optional BetaCacheControlEphemeral or null`

                              Create a cache control breakpoint at this content block.

                            - `defer_loading: optional boolean`

                              If true, tool will not be included in initial system prompt. Only loaded when returned via tool_reference from tool search.

                            - `max_uses: optional number or null`

                              Maximum number of times the tool can be used in the API request.

                              minimum: 1

                            - `strict: optional boolean`

                              When true, guarantees schema validation on tool names and inputs

                            - `user_location: optional BetaUserLocation or null`

                              Parameters for the user's location. Used to provide more relevant search results.

                              - `type: "approximate"`

                              - `city: optional string or null`

                                The city of the user.

                                minLength: 1, maxLength: 255

                              - `country: optional string or null`

                                The two letter [ISO country code](https://en.wikipedia.org/wiki/ISO_3166-1_alpha-2) of the user.

                                minLength: 2, maxLength: 2

                              - `region: optional string or null`

                                The region of the user.

                                minLength: 1, maxLength: 255

                              - `timezone: optional string or null`

                                The [IANA timezone](https://nodatime.org/TimeZones) of the user.

                                minLength: 1, maxLength: 255

                          - `BetaWebFetchTool20250910 object`

                            - `type: "web_fetch_20250910"`

                            - `name: "web_fetch"`

                              Name of the tool.

                              This is how the tool will be called by the model and in `tool_use` blocks.

                            - `allowed_callers: optional array of "direct" or "code_execution_20250825" or "code_execution_20260120" or "code_execution_20260521"`

                              - `"direct"`

                              - `"code_execution_20250825"`

                              - `"code_execution_20260120"`

                              - `"code_execution_20260521"`

                            - `allowed_domains: optional array of string or null`

                              List of domains to allow fetching from

                            - `blocked_domains: optional array of string or null`

                              List of domains to block fetching from

                            - `cache_control: optional BetaCacheControlEphemeral or null`

                              Create a cache control breakpoint at this content block.

                            - `citations: optional BetaCitationsConfigParam or null`

                              Citations configuration for fetched documents. Citations are disabled by default.

                              - `enabled: optional boolean`

                            - `defer_loading: optional boolean`

                              If true, tool will not be included in initial system prompt. Only loaded when returned via tool_reference from tool search.

                            - `max_content_tokens: optional number or null`

                              Maximum number of tokens used by including web page text content in the context. The limit is approximate and does not apply to binary content such as PDFs.

                              minimum: 1

                            - `max_uses: optional number or null`

                              Maximum number of times the tool can be used in the API request.

                              minimum: 1

                            - `strict: optional boolean`

                              When true, guarantees schema validation on tool names and inputs

                            - `url_sources: optional BetaWebFetchURLSources or null`

                              Which sources contribute to the set of URLs the tool may fetch. Omitted means every source.

                              - `client_tool_results: optional BetaWebFetchURLSourceAll or BetaWebFetchURLSourceNone or BetaWebFetchURLSourceOnly or BetaWebFetchURLSourceExcept`

                                Which client tools' results contribute fetchable URLs: "all", "none", or an only or except list of client tool names from tools[].

                                - `BetaWebFetchURLSourceAll object`

                                  The `url_sources` variant under which a source contributes in
                                  full: every result of the tool filter's source, or all user input.

                                  - `type: "all"`

                                - `BetaWebFetchURLSourceNone object`

                                  The `url_sources` variant under which a source contributes nothing:
                                  no result of the tool filter's source, or no user input.

                                  - `type: "none"`

                                - `BetaWebFetchURLSourceOnly object`

                                  The tool filter variant under which only the named tools' results
                                  contribute.

                                  - `type: "only"`

                                  - `tools: array of BetaWebFetchURLSourceToolReference`

                                    - `type: "tool_reference"`

                                    - `name: string`

                                - `BetaWebFetchURLSourceExcept object`

                                  The tool filter variant under which every result but the named
                                  tools' contributes.

                                  - `type: "except"`

                                  - `tools: array of BetaWebFetchURLSourceToolReference`

                                    - `type: "tool_reference"`

                                    - `name: string`

                              - `server_tool_results: optional BetaWebFetchURLSourceAll or BetaWebFetchURLSourceNone or BetaWebFetchURLSourceOnly or BetaWebFetchURLSourceExcept`

                                Which server tools' results contribute fetchable URLs: "all", "none", or an only or except list of server tool names from tools[]; only web_search and web_fetch results ever contribute.

                                - `BetaWebFetchURLSourceAll object`

                                  The `url_sources` variant under which a source contributes in
                                  full: every result of the tool filter's source, or all user input.

                                - `BetaWebFetchURLSourceNone object`

                                  The `url_sources` variant under which a source contributes nothing:
                                  no result of the tool filter's source, or no user input.

                                - `BetaWebFetchURLSourceOnly object`

                                  The tool filter variant under which only the named tools' results
                                  contribute.

                                - `BetaWebFetchURLSourceExcept object`

                                  The tool filter variant under which every result but the named
                                  tools' contributes.

                              - `user_input: optional BetaWebFetchURLSourceAll or BetaWebFetchURLSourceNone`

                                Whether URLs in user messages are fetchable: "all" or "none".

                                - `BetaWebFetchURLSourceAll object`

                                  The `url_sources` variant under which a source contributes in
                                  full: every result of the tool filter's source, or all user input.

                                - `BetaWebFetchURLSourceNone object`

                                  The `url_sources` variant under which a source contributes nothing:
                                  no result of the tool filter's source, or no user input.

                          - `BetaWebSearchTool20260209 object`

                            - `type: "web_search_20260209"`

                            - `name: "web_search"`

                              Name of the tool.

                              This is how the tool will be called by the model and in `tool_use` blocks.

                            - `allowed_callers: optional array of "direct" or "code_execution_20250825" or "code_execution_20260120" or "code_execution_20260521"`

                              - `"direct"`

                              - `"code_execution_20250825"`

                              - `"code_execution_20260120"`

                              - `"code_execution_20260521"`

                            - `allowed_domains: optional array of string or null`

                              If provided, only these domains will be included in results. Cannot be used alongside `blocked_domains`.

                            - `blocked_domains: optional array of string or null`

                              If provided, these domains will never appear in results. Cannot be used alongside `allowed_domains`.

                            - `cache_control: optional BetaCacheControlEphemeral or null`

                              Create a cache control breakpoint at this content block.

                            - `defer_loading: optional boolean`

                              If true, tool will not be included in initial system prompt. Only loaded when returned via tool_reference from tool search.

                            - `max_uses: optional number or null`

                              Maximum number of times the tool can be used in the API request.

                              minimum: 1

                            - `strict: optional boolean`

                              When true, guarantees schema validation on tool names and inputs

                            - `user_location: optional BetaUserLocation or null`

                              Parameters for the user's location. Used to provide more relevant search results.

                          - `BetaWebFetchTool20260209 object`

                            - `type: "web_fetch_20260209"`

                            - `name: "web_fetch"`

                              Name of the tool.

                              This is how the tool will be called by the model and in `tool_use` blocks.

                            - `allowed_callers: optional array of "direct" or "code_execution_20250825" or "code_execution_20260120" or "code_execution_20260521"`

                              - `"direct"`

                              - `"code_execution_20250825"`

                              - `"code_execution_20260120"`

                              - `"code_execution_20260521"`

                            - `allowed_domains: optional array of string or null`

                              List of domains to allow fetching from

                            - `blocked_domains: optional array of string or null`

                              List of domains to block fetching from

                            - `cache_control: optional BetaCacheControlEphemeral or null`

                              Create a cache control breakpoint at this content block.

                            - `citations: optional BetaCitationsConfigParam or null`

                              Citations configuration for fetched documents. Citations are disabled by default.

                            - `defer_loading: optional boolean`

                              If true, tool will not be included in initial system prompt. Only loaded when returned via tool_reference from tool search.

                            - `max_content_tokens: optional number or null`

                              Maximum number of tokens used by including web page text content in the context. The limit is approximate and does not apply to binary content such as PDFs.

                              minimum: 1

                            - `max_uses: optional number or null`

                              Maximum number of times the tool can be used in the API request.

                              minimum: 1

                            - `strict: optional boolean`

                              When true, guarantees schema validation on tool names and inputs

                            - `url_sources: optional BetaWebFetchURLSources or null`

                              Which sources contribute to the set of URLs the tool may fetch. Omitted means every source.

                          - `BetaWebFetchTool20260309 object`

                            Web fetch tool with use_cache parameter for bypassing cached content.

                            - `type: "web_fetch_20260309"`

                            - `name: "web_fetch"`

                              Name of the tool.

                              This is how the tool will be called by the model and in `tool_use` blocks.

                            - `allowed_callers: optional array of "direct" or "code_execution_20250825" or "code_execution_20260120" or "code_execution_20260521"`

                              - `"direct"`

                              - `"code_execution_20250825"`

                              - `"code_execution_20260120"`

                              - `"code_execution_20260521"`

                            - `allowed_domains: optional array of string or null`

                              List of domains to allow fetching from

                            - `blocked_domains: optional array of string or null`

                              List of domains to block fetching from

                            - `cache_control: optional BetaCacheControlEphemeral or null`

                              Create a cache control breakpoint at this content block.

                            - `citations: optional BetaCitationsConfigParam or null`

                              Citations configuration for fetched documents. Citations are disabled by default.

                            - `defer_loading: optional boolean`

                              If true, tool will not be included in initial system prompt. Only loaded when returned via tool_reference from tool search.

                            - `max_content_tokens: optional number or null`

                              Maximum number of tokens used by including web page text content in the context. The limit is approximate and does not apply to binary content such as PDFs.

                              minimum: 1

                            - `max_uses: optional number or null`

                              Maximum number of times the tool can be used in the API request.

                              minimum: 1

                            - `strict: optional boolean`

                              When true, guarantees schema validation on tool names and inputs

                            - `url_sources: optional BetaWebFetchURLSources or null`

                              Which sources contribute to the set of URLs the tool may fetch. Omitted means every source.

                            - `use_cache: optional boolean`

                              Whether to use cached content. Set to false to bypass the cache and fetch fresh content. Only set to false when the user explicitly requests fresh content or when fetching rapidly-changing sources.

                          - `BetaWebSearchTool20260318 object`

                            - `type: "web_search_20260318"`

                            - `name: "web_search"`

                              Name of the tool.

                              This is how the tool will be called by the model and in `tool_use` blocks.

                            - `allowed_callers: optional array of "direct" or "code_execution_20250825" or "code_execution_20260120" or "code_execution_20260521"`

                              - `"direct"`

                              - `"code_execution_20250825"`

                              - `"code_execution_20260120"`

                              - `"code_execution_20260521"`

                            - `allowed_domains: optional array of string or null`

                              If provided, only these domains will be included in results. Cannot be used alongside `blocked_domains`.

                            - `blocked_domains: optional array of string or null`

                              If provided, these domains will never appear in results. Cannot be used alongside `allowed_domains`.

                            - `cache_control: optional BetaCacheControlEphemeral or null`

                              Create a cache control breakpoint at this content block.

                            - `defer_loading: optional boolean`

                              If true, tool will not be included in initial system prompt. Only loaded when returned via tool_reference from tool search.

                            - `max_uses: optional number or null`

                              Maximum number of times the tool can be used in the API request.

                              minimum: 1

                            - `response_inclusion: optional "full" or "excluded"`

                              How this tool's result blocks appear in the API response when the result was consumed by a completed code_execution call in the same turn. 'full' returns the complete content (default). 'excluded' drops the nested server_tool_use and result block pair entirely. Results from direct calls, or from code_execution calls that paused before completing, are always returned in full so they can be sent back on the next turn.

                              - `"full"`

                              - `"excluded"`

                            - `strict: optional boolean`

                              When true, guarantees schema validation on tool names and inputs

                            - `user_location: optional BetaUserLocation or null`

                              Parameters for the user's location. Used to provide more relevant search results.

                          - `BetaWebFetchTool20260318 object`

                            - `type: "web_fetch_20260318"`

                            - `name: "web_fetch"`

                              Name of the tool.

                              This is how the tool will be called by the model and in `tool_use` blocks.

                            - `allowed_callers: optional array of "direct" or "code_execution_20250825" or "code_execution_20260120" or "code_execution_20260521"`

                              - `"direct"`

                              - `"code_execution_20250825"`

                              - `"code_execution_20260120"`

                              - `"code_execution_20260521"`

                            - `allowed_domains: optional array of string or null`

                              List of domains to allow fetching from

                            - `blocked_domains: optional array of string or null`

                              List of domains to block fetching from

                            - `cache_control: optional BetaCacheControlEphemeral or null`

                              Create a cache control breakpoint at this content block.

                            - `citations: optional BetaCitationsConfigParam or null`

                              Citations configuration for fetched documents. Citations are disabled by default.

                            - `defer_loading: optional boolean`

                              If true, tool will not be included in initial system prompt. Only loaded when returned via tool_reference from tool search.

                            - `max_content_tokens: optional number or null`

                              Maximum number of tokens used by including web page text content in the context. The limit is approximate and does not apply to binary content such as PDFs.

                              minimum: 1

                            - `max_uses: optional number or null`

                              Maximum number of times the tool can be used in the API request.

                              minimum: 1

                            - `response_inclusion: optional "full" or "excluded"`

                              How this tool's result blocks appear in the API response when the result was consumed by a completed code_execution call in the same turn. 'full' returns the complete content (default). 'excluded' drops the nested server_tool_use and result block pair entirely. Results from direct calls, or from code_execution calls that paused before completing, are always returned in full so they can be sent back on the next turn.

                              - `"full"`

                              - `"excluded"`

                            - `strict: optional boolean`

                              When true, guarantees schema validation on tool names and inputs

                            - `url_sources: optional BetaWebFetchURLSources or null`

                              Which sources contribute to the set of URLs the tool may fetch. Omitted means every source.

                            - `use_cache: optional boolean`

                              Whether to use cached content. Set to false to bypass the cache and fetch fresh content. Only set to false when the user explicitly requests fresh content or when fetching rapidly-changing sources.

                          - `BetaAdvisorTool20260301 object`

                            - `type: "advisor_20260301"`

                            - `model: Model`

                              The model that will complete your prompt.

                              See [models](https://docs.anthropic.com/en/docs/models-overview) for additional details and options.

                              - `"claude-opus-5-6"`

                                Powerful intelligence for coding, knowledge work, and long-running agents

                              - `"claude-sonnet-5-6"`

                                Efficient model for coding and agents

                              - `"claude-fable-5-2"`

                                Built for the most ambitious work in coding, enterprise workflows, and the sciences

                              - `"claude-mythos-5-2"`

                                Built for the most demanding cybersecurity and life sciences research, available through verification programs

                              - `"claude-haiku-5-5"`

                                Fastest model for high-volume, real-time tasks

                              - `"claude-sonnet-5-5"`

                                Efficient model for coding and agents

                              - `"claude-fable-5-1"`

                                Frontier intelligence for ambitious tasks across coding, scientific discovery, and enterprise workflows

                              - `"claude-opus-5-5"`

                                Powerful intelligence for coding, knowledge work, and long-running agents

                              - `"claude-mythos-5-1"`

                                Our most capable model for cybersecurity and biology research, available through trusted access programs

                              - `"claude-sonnet-5"`

                                Efficient model for coding and agents

                              - `"claude-fable-5"`

                                Next generation of intelligence for the hardest knowledge work and coding problems

                              - `"claude-mythos-5"`

                                Most capable model for cybersecurity and biology research

                              - `"claude-opus-5"`

                                Powerful intelligence for long-running agents and coding

                              - `"claude-opus-4-8"`

                                Powerful intelligence for long-running agents and coding

                              - `"claude-opus-4-7"`

                                Powerful intelligence for long-running agents and coding

                              - `"claude-opus-4-6"`

                                Powerful intelligence for long-running agents and coding

                              - `"claude-sonnet-4-6"`

                                Best combination of speed and intelligence

                              - `"claude-haiku-4-5"`

                              - `"claude-haiku-4-5-20251001"`

                              - `"claude-opus-4-5"`

                                **Deprecated**: Will reach end-of-life on January 22, 2027. Please migrate to claude-opus-5-5. Visit https://docs.anthropic.com/en/docs/resources/model-deprecations for more information.

                                Powerful intelligence for long-running agents and coding

                              - `"claude-opus-4-5-20251101"`

                                **Deprecated**: Will reach end-of-life on January 22, 2027. Please migrate to claude-opus-5-5. Visit https://docs.anthropic.com/en/docs/resources/model-deprecations for more information.

                                Powerful intelligence for long-running agents and coding

                              - `string`

                            - `name: "advisor"`

                              Name of the tool.

                              This is how the tool will be called by the model and in `tool_use` blocks.

                            - `allowed_callers: optional array of "direct" or "code_execution_20250825" or "code_execution_20260120" or "code_execution_20260521"`

                              - `"direct"`

                              - `"code_execution_20250825"`

                              - `"code_execution_20260120"`

                              - `"code_execution_20260521"`

                            - `cache_control: optional BetaCacheControlEphemeral or null`

                              Create a cache control breakpoint at this content block.

                            - `caching: optional BetaCacheControlEphemeral or null`

                              Caching for the advisor's own prompt. When set, each advisor call writes a cache entry at the given TTL so subsequent calls in the same conversation read the stable prefix. When omitted, the advisor prompt is not cached.

                            - `defer_loading: optional boolean`

                              If true, tool will not be included in initial system prompt. Only loaded when returned via tool_reference from tool search.

                            - `max_tokens: optional number or null`

                              Bounds the advisor's total output (thinking + text) per call. When the advisor hits this cap, the returned advisor_result or advisor_redacted_result block carries stop_reason='max_tokens', and a truncation note is appended to the advice text the worker model sees (inside the encrypted blob in redacted mode). When set, the API also passes the advisor its remaining-token budget, so the advisor shapes its output toward the cap. When omitted, the advisor model's default output cap applies and the API doesn't pass a budget.

                              minimum: 1024

                            - `max_uses: optional number or null`

                              Maximum number of times the tool can be used in the API request.

                              minimum: 1

                            - `strict: optional boolean`

                              When true, guarantees schema validation on tool names and inputs

                          - `BetaToolSearchToolBM25_20251119 object`

                            - `type: "tool_search_tool_bm25_20251119" or "tool_search_tool_bm25"`

                              - `"tool_search_tool_bm25_20251119"`

                              - `"tool_search_tool_bm25"`

                            - `name: "tool_search_tool_bm25"`

                              Name of the tool.

                              This is how the tool will be called by the model and in `tool_use` blocks.

                            - `allowed_callers: optional array of "direct" or "code_execution_20250825" or "code_execution_20260120" or "code_execution_20260521"`

                              - `"direct"`

                              - `"code_execution_20250825"`

                              - `"code_execution_20260120"`

                              - `"code_execution_20260521"`

                            - `cache_control: optional BetaCacheControlEphemeral or null`

                              Create a cache control breakpoint at this content block.

                            - `defer_loading: optional boolean`

                              If true, tool will not be included in initial system prompt. Only loaded when returned via tool_reference from tool search.

                            - `strict: optional boolean`

                              When true, guarantees schema validation on tool names and inputs

                          - `BetaToolSearchToolRegex20251119 object`

                            - `type: "tool_search_tool_regex_20251119" or "tool_search_tool_regex"`

                              - `"tool_search_tool_regex_20251119"`

                              - `"tool_search_tool_regex"`

                            - `name: "tool_search_tool_regex"`

                              Name of the tool.

                              This is how the tool will be called by the model and in `tool_use` blocks.

                            - `allowed_callers: optional array of "direct" or "code_execution_20250825" or "code_execution_20260120" or "code_execution_20260521"`

                              - `"direct"`

                              - `"code_execution_20250825"`

                              - `"code_execution_20260120"`

                              - `"code_execution_20260521"`

                            - `cache_control: optional BetaCacheControlEphemeral or null`

                              Create a cache control breakpoint at this content block.

                            - `defer_loading: optional boolean`

                              If true, tool will not be included in initial system prompt. Only loaded when returned via tool_reference from tool search.

                            - `strict: optional boolean`

                              When true, guarantees schema validation on tool names and inputs

                          - `BetaMCPToolset object`

                            Configuration for a group of tools from an MCP server.

                            Allows configuring enabled status and defer_loading for all tools
                            from an MCP server, with optional per-tool overrides.

                            - `type: "mcp_toolset"`

                            - `mcp_server_name: string`

                              Name of the MCP server to configure tools for

                              minLength: 1, maxLength: 255

                            - `cache_control: optional BetaCacheControlEphemeral or null`

                              Create a cache control breakpoint at this content block.

                            - `configs: optional map[BetaMCPToolConfig] or null`

                              Configuration overrides for specific tools, keyed by tool name

                              - `defer_loading: optional boolean`

                              - `enabled: optional boolean`

                            - `default_config: optional BetaMCPToolDefaultConfig`

                              Default configuration applied to all tools from this server

                              - `defer_loading: optional boolean`

                              - `enabled: optional boolean`

                            - `tools: optional array of BetaMCPToolParam or null`

                              The server's tool listing, pinned: when present, the server is not asked for its tools before sampling and exactly these entries, with `default_config` and `configs` applied, are the toolset's tools. Copy it from the `mcp_tool_listing` block of an earlier response.

                              - `input_schema: map[unknown]`

                                The tool's input schema as the MCP server lists it, verbatim.

                              - `name: string`

                                The tool's name as the MCP server lists it (not prefixed with the server name).

                                minLength: 1

                              - `description: optional string or null`

                                The tool's description as the MCP server lists it.

                          - `BetaWaitTool20261101 object`

                            The tool that the model calls when it has nothing to do until a running
                            tool call has a result.

                            Declare it from the first request of a conversation, so that `tools` does not
                            change midway. A request must declare it once `messages` holds a `tool_result`
                            whose `status` is `running`, or a later result for the same call.

                            The API does not wait. After a `wait` call, send your next request when a
                            result is ready, or when any `timeout_seconds` in the `wait` call's input or
                            your `max_wait_seconds` has passed. In that request, answer the `wait` call
                            with a `tool_result` of its own, and send each ready result as a `tool_result`
                            with the `tool_use_id` of the call that it belongs to.

                            - `type: "wait_20261101"`

                            - `name: "wait"`

                              Name of the tool.

                              This is how the tool will be called by the model and in `tool_use` blocks.

                            - `cache_control: optional BetaCacheControlEphemeral or null`

                              Create a cache control breakpoint at this content block.

                            - `max_wait_seconds: optional number`

                              The longest that one wait may last, in seconds. The model is told this limit. The API does not enforce it, so your code must end the wait.

                              minimum: 1, maximum: 86400

                  - `BetaResponseToolRemovalBlock object`

                    An entry of a `compaction` block's `tool_changes`: a tool of the
                    request's `tools` (or an MCP tool or toolset) that the compacted range
                    withdrew. Send it back unchanged.

                    - `type: "tool_removal"`

                      default: tool_removal

                    - `tool: BetaResponseToolChangeToolReference or BetaResponseToolChangeMCPToolReference or BetaResponseToolChangeMCPToolsetReference`

                      A reference to the withdrawn `tools` entry, MCP tool or MCP toolset.

                      - `BetaResponseToolChangeToolReference object`

                        Reference to a single tool, by the name the model uses to call it, as
                        a `compaction` block's `tool_changes` entry reports it: a tool
                        declared in `tools` or defined by an earlier `tool_addition` block.
                        Send it back unchanged with the block.

                      - `BetaResponseToolChangeMCPToolReference object`

                        Reference to a single MCP tool, by its server and its name on that
                        server, as a `compaction` block's `tool_changes` entry reports it.
                        Send it back unchanged with the block.

                      - `BetaResponseToolChangeMCPToolsetReference object`

                        Reference to every tool in the named MCP server's toolset, as a
                        `compaction` block's `tool_changes` entry reports it. Send it back
                        unchanged with the block.

              - `BetaFallbackBlock object`

                Marks the point in `content` where one model's output gives way to the next.

                One block appears per hop where a preceding model actually ran this turn and
                declined. A turn where no preceding model ran and declined has no such
                boundary and carries no block — the signal for whether a fallback model
                served the response is the presence of a `fallback_message` entry in
                `usage.iterations`, not this block.

                The block is treated like a server-tool content block for streaming: it
                arrives via the standard `content_block_start` / `content_block_stop`
                pair and carries no deltas.

                - `type: "fallback"`

                  default: fallback

                - `from: BetaFallbackInfo`

                  The model whose output ends at this point — the model that declined at this hop. When the declining hop is the requested model, its `model` echoes the top-level `model` string the caller sent (alias or canonical); when the declining hop is a fallback model, its `model` is that model's canonical id.

                  - `model: Model`

                    The model that will complete your prompt.

                    See [models](https://docs.anthropic.com/en/docs/models-overview) for additional details and options.

                - `to: BetaFallbackInfo`

                  The fallback model producing the content that follows this block. Its `model` is always the canonical id.

                - `trigger: BetaFallbackRefusalTrigger`

                  What caused the `from` model to hand over at this hop.

                  - `type: "refusal"`

                    default: refusal

                  - `category: "cyber" or "bio" or "frontier_llm" or 3 more or null`

                    The policy category that triggered the `from` model's refusal at this hop. `null` when the refusal doesn't map to a named category. Same vocabulary as `stop_details.category`.

                    - `"cyber"`

                      The request could enable cyber harm, such as malware or exploit development. Benign cybersecurity work can also trigger this category.

                    - `"bio"`

                      The request could enable biological harm, such as dangerous lab methods. Beneficial life sciences work can also trigger this category.

                    - `"frontier_llm"`

                      The request may involve work that could speed up frontier AI development. Adjacent AI research work can also trigger this category.

                    - `"reasoning_extraction"`

                      The request asks the model to reproduce its internal reasoning in the response text. To get reasoning in a structured form instead, use [adaptive thinking](https://platform.claude.com/docs/en/build-with-claude/adaptive-thinking?sdk=http).

                    - `"general_harms"`

                      The request could be related to an area that was determined as harmful. Benign work might sometimes trigger this category.

                    - `"cryptanalysis"`

                      The request could help with research aimed at breaking widely used cryptography deployed in real-world systems, including legacy or deprecated schemes, or at solving the math problems that this cryptography relies on. Benign math and cybersecurity work can also trigger this category.

              - `BetaMCPToolListingBlock object`

                The tool listing the server fetched from an MCP server while producing
                this response. Send the assistant message back unchanged, this block
                included, so later requests use this listing instead of asking the MCP
                server again.

                - `type: "mcp_tool_listing"`

                  default: mcp_tool_listing

                - `mcp_server_name: string`

                - `tools: array of BetaMCPTool`

                  - `input_schema: map[unknown]`

                  - `name: string`

                  - `description: optional string`

            - `context_management: BetaContextManagementResponse or null`

              Context management response.

              Information about context management strategies applied during the request.

              - `applied_edits: array of BetaClearToolUses20250919EditResponse or BetaClearThinking20251015EditResponse`

                List of context management edits that were applied.

                - `BetaClearToolUses20250919EditResponse object`

                  - `type: "clear_tool_uses_20250919"`

                    The type of context management edit applied.

                    default: clear_tool_uses_20250919

                  - `cleared_input_tokens: number`

                    Number of input tokens cleared by this edit.

                    minimum: 0

                  - `cleared_tool_uses: number`

                    Number of tool uses that were cleared.

                    minimum: 0

                - `BetaClearThinking20251015EditResponse object`

                  - `type: "clear_thinking_20251015"`

                    The type of context management edit applied.

                    default: clear_thinking_20251015

                  - `cleared_input_tokens: number`

                    Number of input tokens cleared by this edit.

                    minimum: 0

                  - `cleared_thinking_turns: number`

                    Number of thinking turns that were cleared.

                    minimum: 0

            - `diagnostics: BetaDiagnostics or null`

              Request-level diagnostics. `null` when the request did not supply `diagnostics`, or when it did and no prompt-cache divergence was detected.

              - `cache_miss_reason: BetaCacheMissReason or null`

                Explains why the prompt cache could not fully reuse the prefix from the request identified by `diagnostics.previous_message_id`. `null` means diagnosis is still pending — the response was serialized before the background comparison completed.

                - `BetaCacheMissModelChanged object`

                  A `cache_miss_reason` for a request whose `model` or `speed` differs from the previous request's.

                  See the [cache diagnostics guide](https://platform.claude.com/docs/en/build-with-claude/cache-diagnostics?sdk=http#cache-miss-reason-types) to learn what to change for each reason.

                  - `type: "model_changed"`

                    default: model_changed

                  - `cache_missed_input_tokens: number`

                    Approximate number of input tokens that would have been read from cache had the prefix matched the previous request.

                - `BetaCacheMissSystemChanged object`

                  A `cache_miss_reason` for a request whose `system` differs from the previous request's.

                  See the [cache diagnostics guide](https://platform.claude.com/docs/en/build-with-claude/cache-diagnostics?sdk=http#cache-miss-reason-types) to learn what to change for each reason.

                  - `type: "system_changed"`

                    default: system_changed

                  - `cache_missed_input_tokens: number`

                    Approximate number of input tokens that would have been read from cache had the prefix matched the previous request.

                - `BetaCacheMissToolsChanged object`

                  A `cache_miss_reason` for a request whose `tools` differ from the previous request's, for example because tools were added, removed, or reordered.

                  See the [cache diagnostics guide](https://platform.claude.com/docs/en/build-with-claude/cache-diagnostics?sdk=http#cache-miss-reason-types) to learn what to change for each reason.

                  - `type: "tools_changed"`

                    default: tools_changed

                  - `cache_missed_input_tokens: number`

                    Approximate number of input tokens that would have been read from cache had the prefix matched the previous request.

                - `BetaCacheMissMessagesChanged object`

                  A `cache_miss_reason` for a request whose `messages` differ from the previous request's in an earlier entry, instead of only having entries appended. The `model`, `system`, and `tools` match.

                  See the [cache diagnostics guide](https://platform.claude.com/docs/en/build-with-claude/cache-diagnostics?sdk=http#cache-miss-reason-types) to learn what to change for each reason.

                  - `type: "messages_changed"`

                    default: messages_changed

                  - `cache_missed_input_tokens: number`

                    Approximate number of input tokens that would have been read from cache had the prefix matched the previous request.

                - `BetaCacheMissPreviousMessageNotFound object`

                  A `cache_miss_reason` for when the API doesn't have a stored record of the request that `diagnostics.previous_message_id` references.

                  This doesn't mean that this request changed.

                  See the [cache diagnostics guide](https://platform.claude.com/docs/en/build-with-claude/cache-diagnostics?sdk=http#cache-miss-reason-types) to learn what to change for each reason.

                  - `type: "previous_message_not_found"`

                    default: previous_message_not_found

                - `BetaCacheMissUnavailable object`

                  A `cache_miss_reason` for when the API can't give a diagnosis. The request itself was processed normally.

                  This includes a request whose `model`, `system`, and `tools` match the previous request's but whose other prompt-affecting parameters, such as `thinking` or `tool_choice`, differ.

                  See the [cache diagnostics guide](https://platform.claude.com/docs/en/build-with-claude/cache-diagnostics?sdk=http#cache-miss-reason-types) to learn what to change for each reason.

                  - `type: "unavailable"`

                    default: unavailable

            - `model: Model`

              The model that will complete your prompt.

              See [models](https://docs.anthropic.com/en/docs/models-overview) for additional details and options.

            - `role: "assistant"`

              Conversational role of the generated message.

              This will always be `"assistant"`.

              default: assistant

            - `stop_details: BetaStopDetails or null`

              Structured information about why model output stopped.

              This is `null` when the `stop_reason` has no additional detail to report.

              - `BetaRefusalStopDetails object`

                Structured information about a refusal.

                - `type: "refusal"`

                  default: refusal

                - `category: "cyber" or "bio" or "frontier_llm" or 3 more or null`

                  The policy category that triggered the refusal.

                  `null` when the refusal doesn't map to a named category.

                  - `"cyber"`

                    The request could enable cyber harm, such as malware or exploit development. Benign cybersecurity work can also trigger this category.

                  - `"bio"`

                    The request could enable biological harm, such as dangerous lab methods. Beneficial life sciences work can also trigger this category.

                  - `"frontier_llm"`

                    The request may involve work that could speed up frontier AI development. Adjacent AI research work can also trigger this category.

                  - `"reasoning_extraction"`

                    The request asks the model to reproduce its internal reasoning in the response text. To get reasoning in a structured form instead, use [adaptive thinking](https://platform.claude.com/docs/en/build-with-claude/adaptive-thinking?sdk=http).

                  - `"general_harms"`

                    The request could be related to an area that was determined as harmful. Benign work might sometimes trigger this category.

                  - `"cryptanalysis"`

                    The request could help with research aimed at breaking widely used cryptography deployed in real-world systems, including legacy or deprecated schemes, or at solving the math problems that this cryptography relies on. Benign math and cybersecurity work can also trigger this category.

                - `explanation: string or null`

                  Human-readable explanation of the refusal.

                  This text is not guaranteed to be stable. `null` when no explanation is available for the category.

                - `fallback_credit_token: string or null`

                  Opaque code that refunds the cache-miss cost when retrying this refused
                  request on the fallback model. Pass it as `fallback_credit_token` on the
                  retry request. Expires 5 minutes after the refusal.

                  The retry is sent either with the same request body (`system`, `messages`,
                  `tools`, and other render-shaping fields), or with the same body plus one
                  appended `assistant` message whose content is the partial text (with any
                  trailing whitespace stripped from the final text block) and paired
                  server-tool blocks from this refusal — which also authorizes that
                  appended turn as an assistant-prefill continuation on models that otherwise
                  disallow prefill. A token minted mid-server-tool-loop whose partial content
                  was continuable may only be redeemed the second way — if a same-body retry
                  is rejected with a 400 saying the token must be redeemed by continuing the
                  partial response, retry the second way instead. Either way: same workspace,
                  same platform; a mismatch is a 400. Resending a token for an already-warm
                  prefix is permitted but yields no additional credit.

                  `null` when the refused model isn't eligible for a fallback credit.

                - `fallback_has_prefill_claim: boolean or null`

                  Whether the accompanying `fallback_credit_token` may be redeemed with the
                  appended-assistant retry form. Only set when `fallback_credit_token` is
                  present.

                  `true`: retry by resending the same request body plus one appended
                  `assistant` message whose content is this response's `content` with any
                  trailing whitespace stripped from the final text block and unpaired
                  `tool_use` blocks omitted (the same appended-turn shape described on
                  `fallback_credit_token`), with the token attached. `false`: retry by
                  resending the original request body unchanged, with the token attached —
                  the appended-assistant form is not available for this refusal (no
                  continuable partial content, or the request uses `output_format` or a
                  `tool_choice` that forces tool use). One exception: when the request used
                  `output_format` or a forced `tool_choice` and the refusal arrived after
                  server tools (including MCP connector tools) had already executed, the
                  token may not be redeemable by either retry form; if the exact-body retry
                  is then rejected with a 400 saying the token must be redeemed by
                  continuing the partial response, discard the token and retry without it.

                  Advisory: if an appended-assistant retry is rejected with a 400 despite
                  `true`, fall back to resending the original request body with the token.

                - `recommended_model: string or null`

                  The server's suggested retry target for this refusal. Populated when a fallback attempt could not be made (the fallback model's rate limit was exhausted, or it was overloaded); names the fallback model the caller can retry directly. Null otherwise.

                - `resumption: BetaRefusalStopDetailsResumption or null`

                  Whether another model can take over the turn with a token. `null` when the request does not enable `resumption`. When it is set, `fallback_credit_token` and `fallback_has_prefill_claim` are `null`.

                  - `BetaResumptionAvailableOnOtherModel object`

                    This refusal has a token for another model.

                    - `type: "available_on_other_model"`

                      default: available_on_other_model

                    - `token: string`

                      Opaque token that lets another model take over the turn. Send the request again with `model` set to a permitted fallback target of the model that refused, without `fallbacks`, and with `resumption` set to `{"type": "enabled", "token": "..."}`, using this value as the token. To continue the turn, end `messages` in all of the complete blocks of the turn. To start again, send none of them. The token expires 5 minutes after the refusal.

                  - `BetaResumptionUnavailable object`

                    This stop has no token.

                    - `type: "unavailable"`

                      default: unavailable

              - `BetaPauseStopDetails object`

                The server paused the turn. The caller continues it by sending the request again with the response's content at the end of `messages` in an `assistant` message. That request also sends the token, or disables `resumption`.

                - `type: "pause_turn"`

                  default: pause_turn

                - `resumption: BetaStopDetailsResumption`

                  Whether this stop has a token.

                  - `BetaResumptionAvailable object`

                    This stop has a token.

                    - `type: "available"`

                      default: available

                    - `token: string`

                      Opaque token that continues the turn. Send the request again with the response's content at the end of `messages` in an `assistant` message, and `resumption` set to `{"type": "enabled", "token": "..."}`, using this value as the token.

                      Store the token and send it back unchanged, within 24 hours. It can be far larger than the rest of the response, and its size and encoding can change.

                  - `BetaResumptionUnavailable object`

                    This stop has no token.

              - `BetaMaxTokensStopDetails object`

                The response reached `max_tokens`.

                - `type: "max_tokens"`

                  default: max_tokens

                - `resumption: BetaStopDetailsResumption`

                  Whether this stop has a token.

              - `BetaServerTimeoutStopDetails object`

                The response reached the server timeout.

                - `type: "server_timeout"`

                  default: server_timeout

                - `resumption: BetaStopDetailsResumption`

                  Whether this stop has a token.

              - `BetaEndTurnStopDetails object`

                The model reached a natural stopping point.

                - `type: "end_turn"`

                  default: end_turn

              - `BetaToolUseStopDetails object`

                The model called one or more tools.

                - `type: "tool_use"`

                  default: tool_use

              - `BetaStopSequenceStopDetails object`

                The model wrote a stop sequence.

                - `type: "stop_sequence"`

                  default: stop_sequence

              - `BetaCompactionStopDetails object`

                The server compacted the conversation.

                - `type: "compaction"`

                  default: compaction

              - `BetaModelContextWindowExceededStopDetails object`

                The turn filled the model's context window.

                - `type: "model_context_window_exceeded"`

                  default: model_context_window_exceeded

              - `BetaSchemaEnforcementFailedStopDetails object`

                The model's output didn't match your schema.

                - `type: "schema_enforcement_failed"`

                  default: schema_enforcement_failed

            - `stop_reason: BetaStopReason or null`

              The reason the response stopped.

              Possible values:

              * `"end_turn"`: The model reached a natural stopping point.
              * `"max_tokens"`: The response reached your `max_tokens` limit or the model's maximum.
              * `"stop_sequence"`: The model generated one of your `stop_sequences`.
              * `"tool_use"`: The model called one or more tools.
              * `"pause_turn"`: The API paused a long-running turn. To continue, send the response back as-is in another request.
              * `"refusal"`: Streaming classifiers intervened to handle a possible policy violation.
              * `"model_context_window_exceeded"`: The model reached its context window limit.
              * `"schema_enforcement_failed"`: The model's output didn't match the schema of your output format or strict tool. Discard the response, and don't run its tool calls.

              This value is null only in the `message_start` event of a streaming response.

              - `"end_turn"`

              - `"max_tokens"`

              - `"stop_sequence"`

              - `"tool_use"`

              - `"pause_turn"`

              - `"server_timeout"`

              - `"compaction"`

              - `"refusal"`

              - `"model_context_window_exceeded"`

              - `"schema_enforcement_failed"`

            - `stop_sequence: string or null`

              Which custom stop sequence was generated, if any.

              This value will be a non-null string if one of your custom stop sequences was generated.

            - `usage: BetaUsage`

              Billing and rate-limit usage.

              Anthropic's API bills and rate-limits by token counts, as tokens represent the underlying cost to our systems.

              Under the hood, the API transforms requests into a format suitable for the model. The model's output then goes through a parsing stage before becoming an API response. As a result, the token counts in `usage` will not match one-to-one with the exact visible content of an API request or response.

              For example, `output_tokens` will be non-zero, even for an empty string response from Claude.

              Total input tokens in a request is the summation of `input_tokens`, `cache_creation_input_tokens`, and `cache_read_input_tokens`.

              - `cache_creation: BetaCacheCreation or null`

                Breakdown of cached tokens by TTL

                - `ephemeral_1h_input_tokens: number`

                  The number of input tokens used to create the 1 hour cache entry.

                  default: 0, minimum: 0

                - `ephemeral_5m_input_tokens: number`

                  The number of input tokens used to create the 5 minute cache entry.

                  default: 0, minimum: 0

              - `cache_creation_input_tokens: number or null`

                The number of input tokens used to create the cache entry.

                minimum: 0

              - `cache_read_input_tokens: number or null`

                The number of input tokens read from the cache.

                minimum: 0

              - `fallback_credit: BetaFallbackCreditUsage or null`

                Outcome of the `fallback_credit_token` presented on this request.

                Present on every response to a non-batch request that carried a
                `fallback_credit_token`, in either redemption mode; absent otherwise (batch
                items accept and ignore the token and carry no outcome object).

                - `status: BetaFallbackCreditRedeemed or BetaFallbackCreditNotApplied`

                  Whether the fallback-credit reprice was applied to this response's billing.

                  A union discriminated on `type`. `redeemed`: the retry is billed as if
                  the conversation had been on the retry model all along — including when the
                  resulting shift is zero because there was nothing to move. `not_applied`:
                  no reprice was applied; the arm's `reason` says why.

                  - `BetaFallbackCreditRedeemed object`

                    The reprice was applied: the retry is billed as if the conversation
                    had been on the retry model all along.

                    - `type: "redeemed"`

                      default: redeemed

                  - `BetaFallbackCreditNotApplied object`

                    No reprice was applied; `reason` says why.

                    - `type: "not_applied"`

                      default: not_applied

                    - `reason: "body_mismatch" or "continuation_excluded" or "continuation_only" or 9 more`

                      Why the reprice was not applied.

                      A closed enum; additions to the redemption-check vocabulary arrive as
                      deliberate schema updates.

                      - `"body_mismatch"`

                      - `"continuation_excluded"`

                      - `"continuation_only"`

                      - `"expired"`

                      - `"invalid_target_model"`

                      - `"not_enabled"`

                      - `"reprice_unavailable"`

                      - `"temporarily_unavailable"`

                      - `"variant_fields_present"`

                      - `"wrong_organization"`

                      - `"wrong_platform"`

                      - `"wrong_workspace"`

                    - `remove_to_redeem: optional array of string or null`

                      Request fields to remove before retrying, so the retry can redeem this
                      token.

                      Present exactly when `reason` is `variant_fields_present` — never null,
                      never an empty array; absent otherwise. Fields are named only from your own request, and only after
                      the sealed variant hash matched. A served best-effort retry has already
                      been billed at normal price; nothing redeems retroactively, but a corrected
                      re-send inside the token's five-minute window can still redeem.

              - `inference_geo: string or null`

                The geographic region where inference was performed for this request.

              - `input_tokens: number`

                The number of input tokens which were used.

                minimum: 0

              - `iterations: BetaIterationsUsage or null`

                Per-iteration token usage breakdown.

                Each entry represents one sampling iteration, with its own input/output token counts and cache statistics, discriminated by `type`. For `message` entries (model sampling iterations, such as the turns of a server-side tool use loop), this allows you to:

                - Calculate the context window size from the last `message` entry
                - Understand token accumulation across server-side tool use loops

                A `compaction` entry reports the token usage of the compaction operation itself — the server-side request that summarizes the context being closed — NOT the size of the context that was compacted away, and its token counts can be much smaller than that closed context (for example, a compaction that closes a ~200k-token context can report only a few thousand tokens). Do not derive the context window size from a `compaction` entry, even when it is the last entry. A `compaction` entry's tokens are not included in the top-level `usage` fields. When an input-token trigger is in effect (the default — 150,000 tokens unless configured otherwise), each `compaction` entry closes a context that had reached at least that threshold, though the context can exceed it by the final iteration's output and tool results.

                - `BetaMessageIterationUsage object`

                  Token usage for a sampling iteration.

                  - `type: "message"`

                    Usage for a sampling iteration

                    default: message

                  - `cache_creation: BetaCacheCreation or null`

                    Breakdown of cached tokens by TTL

                  - `cache_creation_input_tokens: number`

                    The number of input tokens used to create the cache entry.

                    default: 0, minimum: 0

                  - `cache_read_input_tokens: number`

                    The number of input tokens read from the cache.

                    default: 0, minimum: 0

                  - `input_tokens: number`

                    The number of input tokens which were used.

                    minimum: 0

                  - `model: Model or null`

                    The model that will complete your prompt.

                    See [models](https://docs.anthropic.com/en/docs/models-overview) for additional details and options.

                  - `output_tokens: number`

                    The number of output tokens which were used.

                    minimum: 0

                - `BetaCompactionIterationUsage object`

                  Token usage for a compaction iteration.

                  - `type: "compaction"`

                    Usage for a compaction iteration

                    default: compaction

                  - `cache_creation: BetaCacheCreation or null`

                    Breakdown of cached tokens by TTL

                  - `cache_creation_input_tokens: number`

                    The number of input tokens used to create the cache entry.

                    default: 0, minimum: 0

                  - `cache_read_input_tokens: number`

                    The number of input tokens read from the cache.

                    default: 0, minimum: 0

                  - `input_tokens: number`

                    The number of input tokens which were used.

                    minimum: 0

                  - `output_tokens: number`

                    The number of output tokens which were used.

                    minimum: 0

                - `BetaAdvisorMessageIterationUsage object`

                  Token usage for an advisor sub-inference iteration.

                  - `type: "advisor_message"`

                    Usage for an advisor sub-inference iteration

                    default: advisor_message

                  - `cache_creation: BetaCacheCreation or null`

                    Breakdown of cached tokens by TTL

                  - `cache_creation_input_tokens: number`

                    The number of input tokens used to create the cache entry.

                    default: 0, minimum: 0

                  - `cache_read_input_tokens: number`

                    The number of input tokens read from the cache.

                    default: 0, minimum: 0

                  - `input_tokens: number`

                    The number of input tokens which were used.

                    minimum: 0

                  - `model: Model`

                    The model that will complete your prompt.

                    See [models](https://docs.anthropic.com/en/docs/models-overview) for additional details and options.

                  - `output_tokens: number`

                    The number of output tokens which were used.

                    minimum: 0

                - `BetaFallbackMessageIterationUsage object`

                  Token usage for the fallback-model attempt of a server-side fallback request.

                  The terminal entry of a fallback-served turn: when a fallback hop's
                  output is the returned message, the entry for the iteration that
                  completed it carries this type in place of `message`. A declined hop
                  and the serving hop's earlier tool-loop iterations produce `message`
                  entries. Whether a fallback model served the response is signalled by
                  the presence of this entry in `usage.iterations`.

                  - `type: "fallback_message"`

                    Usage for the fallback-model attempt that served the response

                    default: fallback_message

                  - `cache_creation: BetaCacheCreation or null`

                    Breakdown of cached tokens by TTL

                  - `cache_creation_input_tokens: number`

                    The number of input tokens used to create the cache entry.

                    default: 0, minimum: 0

                  - `cache_read_input_tokens: number`

                    The number of input tokens read from the cache.

                    default: 0, minimum: 0

                  - `input_tokens: number`

                    The number of input tokens which were used.

                    minimum: 0

                  - `model: Model`

                    The model that will complete your prompt.

                    See [models](https://docs.anthropic.com/en/docs/models-overview) for additional details and options.

                  - `output_tokens: number`

                    The number of output tokens which were used.

                    minimum: 0

              - `output_tokens: number`

                The number of output tokens which were used.

                minimum: 0

              - `output_tokens_details: BetaOutputTokensDetails or null`

                Breakdown of output tokens by category.

                `output_tokens` remains the inclusive, authoritative total used for billing.
                This object provides a read-only decomposition for observability — for example,
                how many of the billed output tokens were spent on internal reasoning that may
                have been summarized before being returned to you.

                - `thinking_tokens: number`

                  Number of output tokens the model generated as internal reasoning, including
                  the thinking-block delimiter tokens.

                  Reflects the raw reasoning the model produced, not the (possibly shorter)
                  summarized thinking text returned in the response body. It may differ from the model's exact
                  generation count by a small number of tokens. Always ≤ `output_tokens`;
                  `output_tokens - thinking_tokens` approximates the non-reasoning output.

                  default: 0, minimum: 0

              - `server_tool_use: BetaServerToolUsage or null`

                The number of server tool requests.

                - `web_fetch_requests: number`

                  The number of web fetch tool requests.

                  default: 0, minimum: 0

                - `web_search_requests: number`

                  The number of web search tool requests.

                  default: 0, minimum: 0

              - `service_tier: "standard" or "priority" or "batch" or null`

                If the request used the priority, standard, or batch tier.

                - `"standard"`

                - `"priority"`

                - `"batch"`

              - `speed: "standard" or "fast" or null`

                The inference speed mode used for this request.

                - `"standard"`

                - `"fast"`

            - `incomplete_content: optional array of BetaIncompleteContentBlock`

              The block that was left out of `content` because the response stopped before the block finished. `[]` when no block was left out or the block is not shown, and in `message_start`: a streaming client builds the list from the block that closes with `incomplete: true`. Do not send an item back in a request.

              - `BetaIncompleteTextBlock object`

                - `type: "incomplete_text"`

                  default: incomplete_text

                - `citations: array of BetaTextCitation or null`

                  - `BetaCitationCharLocation object`

                  - `BetaCitationPageLocation object`

                  - `BetaCitationContentBlockLocation object`

                  - `BetaCitationsWebSearchResultLocation object`

                  - `BetaCitationSearchResultLocation object`

                - `text: string`

              - `BetaIncompleteThinkingBlock object`

                - `type: "incomplete_thinking"`

                  default: incomplete_thinking

                - `thinking: string`

              - `BetaIncompleteToolUseBlock object`

                - `type: "incomplete_tool_use"`

                  default: incomplete_tool_use

                - `name: string`

                - `partial_json: string`

                  The input so far. It can be empty, and it can be invalid JSON.

                - `tool_use_id: string`

                - `toolset_name: string or null`

                - `caller: optional BetaToolUseCaller`

                  Which party invoked the tool call: the model directly, or a server tool on its behalf.

                  - `BetaDirectCaller object`

                    Tool invocation directly from the model.

                  - `BetaServerToolCaller object`

                    Tool invocation generated by a server-side tool.

                  - `BetaServerToolCaller20260120 object`

              - `BetaIncompleteServerToolUseBlock object`

                - `type: "incomplete_server_tool_use"`

                  default: incomplete_server_tool_use

                - `name: string`

                - `partial_json: string`

                  The input so far. It can be empty, and it can be invalid JSON.

                - `tool_use_id: string`

                - `caller: optional BetaToolUseCaller`

                  Which party invoked the tool call: the model directly, or a server tool on its behalf.

              - `BetaIncompleteMCPToolUseBlock object`

                - `type: "incomplete_mcp_tool_use"`

                  default: incomplete_mcp_tool_use

                - `name: string`

                - `partial_json: string`

                  The input so far. It can be empty, and it can be invalid JSON.

                - `server_name: string`

                - `tool_use_id: string`

            - `input_transformations: optional array of BetaInputTransformation or null`

              Changes the API made to the request's input before showing it to the model,
              and blocks that failed a binding check but were left unchanged: one entry per
              block, in request order. Two entry types today. `thinking_dropped` — a
              `thinking`, `redacted_thinking` or `connector_text` block from the request's
              `messages` that was removed from the prompt instead of being shown to the
              model because it failed a binding check. `thinking_mismatch_allowed` — a
              `thinking` or `redacted_thinking` block that failed the conversation check
              (the conversation before it differs from the one it was created in, or it
              carries no record of one on a model that requires it) and was shown to the
              model all the same, because that check is not enforced for this request.
              More entry types may be added over time; ignore types you do not recognize.

              Requires `anthropic-beta: thinking-binding-controls-2026-08-01`. With this
              header, models that support extended thinking always return this array, even
              if it's empty (`[]`). Without the header, the API can still remove blocks but
              won't report them. Removed blocks don't count toward `usage.input_tokens`;
              blocks left in place do. When streaming, the array arrives in `message_start`.
              If a `message_delta` event sends the array again, use the last copy. After a
              mid-stream server-side model fallback, that copy lists the entries for the
              model that served the response.

              - `BetaThinkingDroppedInputTransformation object`

                - `type: "thinking_dropped"`

                  Always `thinking_dropped` for this entry type.

                  default: thinking_dropped

                - `path: string`

                  Where the removed block was in your request, as `messages.{i}.content.{j}`:
                  `i` indexes the `messages` array you sent and `j` that message's `content`
                  array — the same form error messages use.

                - `reason: "model_binding_mismatch" or "prefix_binding_mismatch" or "organization_binding_mismatch" or "end_user_binding_mismatch"`

                  Which binding check removed the block: `model_binding_mismatch` — it was
                  created by a model whose reasoning the requested model may not read;
                  `prefix_binding_mismatch` — the conversation before it differs from the
                  conversation it was created in (the rest of that turn's consecutive thinking
                  blocks are removed with it, each with this reason);
                  `organization_binding_mismatch` — it was created under a different
                  organization (an Anthropic organization, AWS account or Google Cloud project)
                  and this organization is not one of its additional organizations;
                  `end_user_binding_mismatch` — it was created for a different end user, or
                  was removed by the consumer-organization binding. A block that would fail
                  several checks reports one reason, in this order of precedence:
                  `organization_binding_mismatch`, `end_user_binding_mismatch`,
                  `model_binding_mismatch`, `prefix_binding_mismatch`.

                  - `"model_binding_mismatch"`

                  - `"prefix_binding_mismatch"`

                  - `"organization_binding_mismatch"`

                  - `"end_user_binding_mismatch"`

              - `BetaThinkingMismatchAllowedInputTransformation object`

                - `type: "thinking_mismatch_allowed"`

                  Always `thinking_mismatch_allowed` for this entry type.

                  default: thinking_mismatch_allowed

                - `path: string`

                  Where the block is in your request, as `messages.{i}.content.{j}`:
                  `i` indexes the `messages` array you sent and `j` that message's `content`
                  array — the same form error messages use.

                - `reason: "model_binding_mismatch" or "prefix_binding_mismatch" or "organization_binding_mismatch" or "end_user_binding_mismatch"`

                  Which binding check the block failed; the block was shown to the model all
                  the same. Always `prefix_binding_mismatch` today — the conversation before
                  the block differs from the conversation it was created in, or the block
                  carries no record of one on a model that requires it. Were the check
                  enforced for this request, the block would have been removed or the request
                  rejected (`thinking.block_binding.prefix_mismatch_behavior`). A removal also
                  takes the rest of that turn's consecutive thinking blocks, whereas here each
                  block is checked on its own, so `thinking_mismatch_allowed` entries are a
                  lower bound on what enforcement would remove.

                  - `"model_binding_mismatch"`

                  - `"prefix_binding_mismatch"`

                  - `"organization_binding_mismatch"`

                  - `"end_user_binding_mismatch"`

      - `content_unavailable_reason: BetaComplianceReviewContentUnavailableReason or null`

        Why `content` is null. Null when `content` is set. New types can appear, so accept a type that you don't know.

        - `BetaComplianceReviewContentNotCaptured object`

          No copy of the message was stored.

          - `type: "not_captured"`

        - `BetaComplianceReviewStoredCopyUnavailable object`

          A copy of the message was stored and can't be returned.

          - `type: "stored_copy_unavailable"`

      - `message_id: string`

        The ID of the message, such as `msg_...`.

      - `model: string or null`

        The model that the call named. Null when none was recorded.

  - `item_id: string`

    The ID of the item. For a message, its own ID, such as `msg_...`.

  - `organization_id: string`

    The UUID of the organization that the item belongs to. For a message, the organization that sent it.

  - `read_reason: BetaComplianceReviewReadReason`

    Why the item is readable. New types can appear, so accept a type that you don't know.

    - `BetaComplianceReviewSafeguardsReason object`

      Anthropic flagged the item for your organization to review.

      - `type: "safeguards_review"`

  - `user_profile_id: string or null`

    The ID of the user profile that the item was attributed to (`uprof_...`). Null when none was recorded.

  - `workspace_id: string or null`

    The ID of the workspace (`wrkspc_...`). Null when the item isn't attributed to a workspace.

### Beta Compliance Review Item Details

- `BetaComplianceReviewItemDetails = BetaComplianceReviewMessageDetails`

  What is particular to one kind of review item.

  - `BetaComplianceReviewMessageDetails object`

    A message sent to Claude.

    - `type: "message"`

    - `content: BetaComplianceReviewMessageContent or null`

      The stored request and response. Null when `content_unavailable_reason` is set. New types can appear, so accept a type that you don't know.

      - `BetaComplianceReviewCreateMessageContent object`

        A request to create a message, and its response.

        - `type: "create_message"`

        - `request: map[unknown]`

          The `POST /v1/messages` request body, without thinking blocks or unpublished fields. For a user's message from an Anthropic app, such as Claude Code, `system` is a placeholder.

        - `response: BetaMessage or null`

          The model's `Message`, without thinking blocks or unpublished fields. Null when no response was stored, for example because the client disconnected.

          - `type: "message"`

            Object type.

            For Messages, this is always `"message"`.

            default: message

          - `id: string`

            Unique object identifier.

            The format and length of IDs may change over time.

          - `container: BetaContainer or null`

            Information about the container used in this request.

            This will be non-null if a container tool (e.g. code execution) was used.

            - `id: string`

              Identifier for the container used in this request

            - `expires_at: string`

              The time at which the container will expire.

              format: date-time

            - `skills: array of BetaContainerSkill or null`

              Skills loaded in the container

              - `type: "anthropic" or "custom"`

                Type of skill - either 'anthropic' (built-in) or 'custom' (user-defined)

                - `"anthropic"`

                - `"custom"`

              - `skill_id: string`

                Skill ID

                minLength: 1, maxLength: 64

              - `version: string`

                The resolved version: a skill version ID for custom skills.

                minLength: 1, maxLength: 64

          - `content: array of BetaContentBlock`

            Content generated by the model.

            This is an array of content blocks, each of which has a `type` that determines its shape.

            Example:

            ```json
            [{"type": "text", "text": "Hi, I'm Claude."}]
            ```

            If the request input `messages` ended with an `assistant` turn, then the response `content` will continue directly from that last turn. You can use this to constrain the model's output.

            For example, if the input `messages` were:

            ```json
            [
              {"role": "user", "content": "What's the Greek name for Sun? (A) Sol (B) Helios (C) Sun"},
              {"role": "assistant", "content": "The best answer is ("}
            ]
            ```

            Then the response `content` might be:

            ```json
            [{"type": "text", "text": "B)"}]
            ```

            - `BetaTextBlock object`

              - `type: "text"`

                default: text

              - `citations: array of BetaTextCitation or null`

                Citations supporting the text block.

                The type of citation returned will depend on the type of document being cited. Citing a PDF results in `page_location`, plain text results in `char_location`, and content document results in `content_block_location`.

                - `BetaCitationCharLocation object`

                  - `type: "char_location"`

                    default: char_location

                  - `cited_text: string`

                  - `document_index: number`

                    minimum: 0

                  - `document_title: string or null`

                  - `end_char_index: number`

                  - `file_id: string or null`

                  - `start_char_index: number`

                    minimum: 0

                - `BetaCitationPageLocation object`

                  - `type: "page_location"`

                    default: page_location

                  - `cited_text: string`

                  - `document_index: number`

                    minimum: 0

                  - `document_title: string or null`

                  - `end_page_number: number`

                  - `file_id: string or null`

                  - `start_page_number: number`

                    minimum: 1

                - `BetaCitationContentBlockLocation object`

                  - `type: "content_block_location"`

                    default: content_block_location

                  - `cited_text: string`

                    The full text of the cited block range, concatenated.

                    Always equals the contents of `content[start_block_index:end_block_index]` joined together. The text block is the minimal citable unit; this field is never a substring of a single block. Not counted toward output tokens, and not counted toward input tokens when sent back in subsequent turns.

                  - `document_index: number`

                    minimum: 0

                  - `document_title: string or null`

                  - `end_block_index: number`

                    Exclusive 0-based end index of the cited block range in the source's `content` array.

                    Always greater than `start_block_index`; a single-block citation has `end_block_index = start_block_index + 1`.

                  - `file_id: string or null`

                  - `start_block_index: number`

                    0-based index of the first cited block in the source's `content` array.

                    minimum: 0

                - `BetaCitationsWebSearchResultLocation object`

                  - `type: "web_search_result_location"`

                    default: web_search_result_location

                  - `cited_text: string`

                  - `encrypted_index: string`

                  - `title: string or null`

                    maxLength: 512

                  - `url: string`

                - `BetaCitationSearchResultLocation object`

                  - `type: "search_result_location"`

                    default: search_result_location

                  - `cited_text: string`

                    The full text of the cited block range, concatenated.

                    Always equals the contents of `content[start_block_index:end_block_index]` joined together. The text block is the minimal citable unit; this field is never a substring of a single block. Not counted toward output tokens, and not counted toward input tokens when sent back in subsequent turns.

                  - `end_block_index: number`

                    Exclusive 0-based end index of the cited block range in the source's `content` array.

                    Always greater than `start_block_index`; a single-block citation has `end_block_index = start_block_index + 1`.

                  - `search_result_index: number`

                    0-based index of the cited search result among all `search_result` content blocks in the request, in the order they appear across messages and tool results.

                    Counted separately from `document_index`; server-side web search results are not included in this count.

                    minimum: 0

                  - `source: string`

                  - `start_block_index: number`

                    0-based index of the first cited block in the source's `content` array.

                    minimum: 0

                  - `title: string or null`

              - `text: string`

            - `BetaThinkingBlock object`

              - `type: "thinking"`

                default: thinking

              - `signature: string`

                A value used to verify that this thinking block was generated by Claude when it is passed back to the API.

                This is an opaque field and should not be interpreted or parsed. When passing thinking blocks back to the API (required when using tools with extended thinking), pass them back exactly as received, with this field intact.

                See [extended thinking](https://platform.claude.com/docs/en/build-with-claude/extended-thinking?sdk=http) for details.

              - `thinking: string`

                The text of Claude's thinking process for this block.

            - `BetaRedactedThinkingBlock object`

              - `type: "redacted_thinking"`

                default: redacted_thinking

              - `data: string`

                The contents of this redacted thinking block, returned when portions of the model's thinking were safety-redacted. This field is opaque and encrypted, with no readable content.

                Pass `redacted_thinking` blocks back to the API unchanged when continuing a multi-turn conversation.

                See [extended thinking](https://platform.claude.com/docs/en/build-with-claude/extended-thinking?sdk=http#redacted-thinking-blocks) for details.

            - `BetaToolUseBlock object`

              - `type: "tool_use"`

                default: tool_use

              - `id: string`

                pattern: ^[a-zA-Z0-9_-]+$

              - `input: map[unknown]`

              - `name: string`

                minLength: 1

              - `caller: optional BetaDirectCaller or BetaServerToolCaller or BetaServerToolCaller20260120`

                - `BetaDirectCaller object`

                  Tool invocation directly from the model.

                  - `type: "direct"`

                - `BetaServerToolCaller object`

                  Tool invocation generated by a server-side tool.

                  - `type: "code_execution_20250825"`

                  - `tool_id: string`

                    pattern: ^srvtoolu_[a-zA-Z0-9_]+$

                - `BetaServerToolCaller20260120 object`

                  - `type: "code_execution_20260120"`

                  - `tool_id: string`

                    pattern: ^srvtoolu_[a-zA-Z0-9_]+$

              - `toolset_name: optional string or null`

                For a toolset member tool_use, the toolset family.

                minLength: 1, maxLength: 64, pattern: ^[a-zA-Z0-9_-]+$

            - `BetaServerToolUseBlock object`

              - `type: "server_tool_use"`

                default: server_tool_use

              - `id: string`

                pattern: ^srvtoolu_[a-zA-Z0-9_]+$

              - `input: map[unknown]`

              - `name: "advisor" or "web_search" or "web_fetch" or 5 more`

                - `"advisor"`

                - `"web_search"`

                - `"web_fetch"`

                - `"code_execution"`

                - `"bash_code_execution"`

                - `"text_editor_code_execution"`

                - `"tool_search_tool_regex"`

                - `"tool_search_tool_bm25"`

              - `caller: optional BetaDirectCaller or BetaServerToolCaller or BetaServerToolCaller20260120`

                - `BetaDirectCaller object`

                  Tool invocation directly from the model.

                - `BetaServerToolCaller object`

                  Tool invocation generated by a server-side tool.

                - `BetaServerToolCaller20260120 object`

            - `BetaWebSearchToolResultBlock object`

              - `type: "web_search_tool_result"`

                default: web_search_tool_result

              - `content: BetaWebSearchToolResultBlockContent`

                - `BetaWebSearchToolResultErrorObject object`

                  - `type: "web_search_tool_result_error"`

                    default: web_search_tool_result_error

                  - `error_code: BetaWebSearchToolResultErrorCode`

                    - `"invalid_tool_input"`

                    - `"unavailable"`

                    - `"max_uses_exceeded"`

                    - `"too_many_requests"`

                    - `"query_too_long"`

                    - `"request_too_large"`

                - `array of BetaWebSearchResultBlock`

                  - `type: "web_search_result"`

                    default: web_search_result

                  - `encrypted_content: string`

                  - `page_age: string or null`

                  - `title: string`

                  - `url: string`

              - `tool_use_id: string`

                pattern: ^srvtoolu_[a-zA-Z0-9_]+$

              - `caller: optional BetaDirectCaller or BetaServerToolCaller or BetaServerToolCaller20260120`

                - `BetaDirectCaller object`

                  Tool invocation directly from the model.

                - `BetaServerToolCaller object`

                  Tool invocation generated by a server-side tool.

                - `BetaServerToolCaller20260120 object`

            - `BetaWebFetchToolResultBlock object`

              - `type: "web_fetch_tool_result"`

                default: web_fetch_tool_result

              - `content: BetaWebFetchToolResultErrorBlock or BetaWebFetchBlock`

                - `BetaWebFetchToolResultErrorBlock object`

                  - `type: "web_fetch_tool_result_error"`

                    default: web_fetch_tool_result_error

                  - `error_code: BetaWebFetchToolResultErrorCode`

                    - `"invalid_tool_input"`

                    - `"url_too_long"`

                    - `"url_not_allowed"`

                    - `"url_not_in_prior_context"`

                    - `"url_not_accessible"`

                    - `"unsupported_content_type"`

                    - `"too_many_requests"`

                    - `"max_uses_exceeded"`

                    - `"unavailable"`

                    - `"content_too_large"`

                - `BetaWebFetchBlock object`

                  - `type: "web_fetch_result"`

                    default: web_fetch_result

                  - `content: BetaDocumentBlock`

                    - `type: "document"`

                      default: document

                    - `citations: BetaCitationConfig or null`

                      Citation configuration for the document

                      - `enabled: boolean`

                        default: false

                    - `source: BetaBase64PDFSource or BetaPlainTextSource`

                      - `BetaBase64PDFSource object`

                        - `type: "base64"`

                        - `data: string`

                          format: byte

                        - `media_type: "application/pdf"`

                      - `BetaPlainTextSource object`

                        - `type: "text"`

                        - `data: string`

                        - `media_type: "text/plain"`

                    - `title: string or null`

                      The title of the document

                  - `retrieved_at: string or null`

                    ISO 8601 timestamp when the content was retrieved

                  - `url: string`

                    Fetched content URL

              - `tool_use_id: string`

                pattern: ^srvtoolu_[a-zA-Z0-9_]+$

              - `caller: optional BetaDirectCaller or BetaServerToolCaller or BetaServerToolCaller20260120`

                - `BetaDirectCaller object`

                  Tool invocation directly from the model.

                - `BetaServerToolCaller object`

                  Tool invocation generated by a server-side tool.

                - `BetaServerToolCaller20260120 object`

            - `BetaAdvisorToolResultBlock object`

              - `type: "advisor_tool_result"`

                default: advisor_tool_result

              - `content: BetaAdvisorToolResultErrorObject or BetaAdvisorResultBlock or BetaAdvisorRedactedResultBlock`

                - `BetaAdvisorToolResultErrorObject object`

                  - `type: "advisor_tool_result_error"`

                    default: advisor_tool_result_error

                  - `error_code: "max_uses_exceeded" or "prompt_too_long" or "too_many_requests" or 4 more`

                    - `"max_uses_exceeded"`

                    - `"prompt_too_long"`

                    - `"too_many_requests"`

                    - `"overloaded"`

                    - `"unavailable"`

                    - `"execution_time_exceeded"`

                    - `"model_not_found"`

                - `BetaAdvisorResultBlock object`

                  - `type: "advisor_result"`

                    default: advisor_result

                  - `stop_reason: string or null`

                    The advisor sub-inference's stop reason (same values as the top-level message `stop_reason`). `max_tokens` indicates the advisor's output was truncated at the tool's `max_tokens` value or the advisor model's policy cap.

                  - `text: string`

                - `BetaAdvisorRedactedResultBlock object`

                  - `type: "advisor_redacted_result"`

                    default: advisor_redacted_result

                  - `encrypted_content: string`

                    Opaque blob containing the advisor's output. Round-trip verbatim; do not inspect or modify.

                  - `stop_reason: string or null`

                    The advisor sub-inference's stop reason (same values as the top-level message `stop_reason`).

              - `tool_use_id: string`

                pattern: ^srvtoolu_[a-zA-Z0-9_]+$

            - `BetaCodeExecutionToolResultBlock object`

              - `type: "code_execution_tool_result"`

                default: code_execution_tool_result

              - `content: BetaCodeExecutionToolResultBlockContent`

                - `BetaCodeExecutionToolResultErrorObject object`

                  - `type: "code_execution_tool_result_error"`

                    default: code_execution_tool_result_error

                  - `error_code: BetaCodeExecutionToolResultErrorCode`

                    - `"invalid_tool_input"`

                    - `"unavailable"`

                    - `"too_many_requests"`

                    - `"execution_time_exceeded"`

                - `BetaCodeExecutionResultBlock object`

                  - `type: "code_execution_result"`

                    default: code_execution_result

                  - `content: array of BetaCodeExecutionOutputBlock`

                    - `type: "code_execution_output"`

                      default: code_execution_output

                    - `file_id: string`

                  - `return_code: number`

                  - `stderr: string`

                  - `stdout: string`

                - `BetaEncryptedCodeExecutionResultBlock object`

                  The output and exit code of Python code that Claude ran with the code execution tool, with standard output in encrypted form.

                  The API returns this block in place of `code_execution_result` when the code called the web search tool.

                  See the [programmatic tool calling guide](https://platform.claude.com/docs/en/agents-and-tools/tool-use/programmatic-tool-calling?sdk=http) to learn more about programmatic tool calling.

                  - `type: "encrypted_code_execution_result"`

                    default: encrypted_code_execution_result

                  - `content: array of BetaCodeExecutionOutputBlock`

                    - `type: "code_execution_output"`

                      default: code_execution_output

                    - `file_id: string`

                  - `encrypted_stdout: string`

                  - `return_code: number`

                  - `stderr: string`

              - `tool_use_id: string`

                pattern: ^srvtoolu_[a-zA-Z0-9_]+$

            - `BetaBashCodeExecutionToolResultBlock object`

              - `type: "bash_code_execution_tool_result"`

                default: bash_code_execution_tool_result

              - `content: BetaBashCodeExecutionToolResultErrorObject or BetaBashCodeExecutionResultBlock`

                - `BetaBashCodeExecutionToolResultErrorObject object`

                  - `type: "bash_code_execution_tool_result_error"`

                    default: bash_code_execution_tool_result_error

                  - `error_code: "invalid_tool_input" or "unavailable" or "too_many_requests" or 2 more`

                    - `"invalid_tool_input"`

                    - `"unavailable"`

                    - `"too_many_requests"`

                    - `"execution_time_exceeded"`

                    - `"output_file_too_large"`

                - `BetaBashCodeExecutionResultBlock object`

                  - `type: "bash_code_execution_result"`

                    default: bash_code_execution_result

                  - `content: array of BetaBashCodeExecutionOutputBlock`

                    - `type: "bash_code_execution_output"`

                      default: bash_code_execution_output

                    - `file_id: string`

                  - `return_code: number`

                  - `stderr: string`

                  - `stdout: string`

              - `tool_use_id: string`

                pattern: ^srvtoolu_[a-zA-Z0-9_]+$

            - `BetaTextEditorCodeExecutionToolResultBlock object`

              - `type: "text_editor_code_execution_tool_result"`

                default: text_editor_code_execution_tool_result

              - `content: BetaTextEditorCodeExecutionToolResultErrorObject or BetaTextEditorCodeExecutionViewResultBlock or BetaTextEditorCodeExecutionCreateResultBlock or BetaTextEditorCodeExecutionStrReplaceResultBlock`

                - `BetaTextEditorCodeExecutionToolResultErrorObject object`

                  - `type: "text_editor_code_execution_tool_result_error"`

                    default: text_editor_code_execution_tool_result_error

                  - `error_code: "invalid_tool_input" or "unavailable" or "too_many_requests" or 2 more`

                    - `"invalid_tool_input"`

                    - `"unavailable"`

                    - `"too_many_requests"`

                    - `"execution_time_exceeded"`

                    - `"file_not_found"`

                  - `error_message: string or null`

                - `BetaTextEditorCodeExecutionViewResultBlock object`

                  - `type: "text_editor_code_execution_view_result"`

                    default: text_editor_code_execution_view_result

                  - `content: string`

                  - `file_type: "text" or "image" or "pdf"`

                    - `"text"`

                    - `"image"`

                    - `"pdf"`

                  - `num_lines: number or null`

                  - `start_line: number or null`

                  - `total_lines: number or null`

                - `BetaTextEditorCodeExecutionCreateResultBlock object`

                  - `type: "text_editor_code_execution_create_result"`

                    default: text_editor_code_execution_create_result

                  - `is_file_update: boolean`

                - `BetaTextEditorCodeExecutionStrReplaceResultBlock object`

                  - `type: "text_editor_code_execution_str_replace_result"`

                    default: text_editor_code_execution_str_replace_result

                  - `lines: array of string or null`

                  - `new_lines: number or null`

                  - `new_start: number or null`

                  - `old_lines: number or null`

                  - `old_start: number or null`

              - `tool_use_id: string`

                pattern: ^srvtoolu_[a-zA-Z0-9_]+$

            - `BetaToolSearchToolResultBlock object`

              - `type: "tool_search_tool_result"`

                default: tool_search_tool_result

              - `content: BetaToolSearchToolResultErrorObject or BetaToolSearchToolSearchResultBlock`

                - `BetaToolSearchToolResultErrorObject object`

                  - `type: "tool_search_tool_result_error"`

                    default: tool_search_tool_result_error

                  - `error_code: "invalid_tool_input" or "unavailable" or "too_many_requests" or "execution_time_exceeded"`

                    - `"invalid_tool_input"`

                    - `"unavailable"`

                    - `"too_many_requests"`

                    - `"execution_time_exceeded"`

                  - `error_message: string or null`

                - `BetaToolSearchToolSearchResultBlock object`

                  - `type: "tool_search_tool_search_result"`

                    default: tool_search_tool_search_result

                  - `tool_references: array of BetaToolReferenceBlock`

                    - `type: "tool_reference"`

                      default: tool_reference

                    - `tool_name: string`

                      minLength: 1, maxLength: 256, pattern: ^[a-zA-Z0-9_-]{1,256}$

              - `tool_use_id: string`

                pattern: ^srvtoolu_[a-zA-Z0-9_]+$

            - `BetaMCPToolUseBlock object`

              - `type: "mcp_tool_use"`

                default: mcp_tool_use

              - `id: string`

                pattern: ^[a-zA-Z0-9_-]+$

              - `input: map[unknown]`

              - `name: string`

                The name of the MCP tool

              - `server_name: string`

                The name of the MCP server

            - `BetaMCPToolResultBlock object`

              - `type: "mcp_tool_result"`

                default: mcp_tool_result

              - `content: string or array of BetaMCPToolResultContent`

                - `string`

                - `BetaMCPToolResultBlockContent = array of BetaMCPToolResultContent`

                  - `BetaTextBlock object`

                  - `BetaMCPToolResultImageBlock object`

                    An image that an MCP tool returned. A `text` block takes the place of an image that is left out.

                    - `type: "image"`

                      default: image

                    - `source: BetaBase64ImageSource`

                      The image's media type and base64 data.

                      - `BetaBase64ImageSource object`

                        - `type: "base64"`

                        - `data: string`

                          format: byte

                        - `media_type: "image/jpeg" or "image/png" or "image/gif" or "image/webp"`

                          - `"image/jpeg"`

                          - `"image/png"`

                          - `"image/gif"`

                          - `"image/webp"`

              - `is_error: boolean`

                default: false

              - `tool_use_id: string`

                pattern: ^[a-zA-Z0-9_-]+$

            - `BetaContainerUploadBlock object`

              Response model for a file uploaded to the container.

              - `type: "container_upload"`

                default: container_upload

              - `file_id: string`

            - `BetaCompactionBlock object`

              A summary that stands in for the messages it summarizes.

              A block that carries a `signature` (the compact-2026-09-04 beta) never has
              null content. A block without a `signature` has null content when no
              summary was produced. A block with null content can be sent back as
              returned, and the server ignores it.

              - `type: "compaction"`

                default: compaction

              - `content: string or null`

                The summary text, or null when no summary was produced. Never null on a block that carries a `signature`.

              - `encrypted_content: string or null`

                Opaque metadata from prior compaction, to be round-tripped verbatim

              - `signature: optional string or null`

                Signature over the summary, to be sent back with the block verbatim

              - `tool_changes: optional array of BetaResponseToolAdditionBlock or BetaResponseToolRemovalBlock or null`

                Under compact-2026-09-04, the `tool_addition` and `tool_removal` blocks that take the request's `tools` to the tool set in effect when the summarized messages end. Absent, never `[]`, when those messages held no tool block or the server did not record the changes. The request's `tools` then apply after the summary, and a caller that still needs the changes sends them itself in a `role: "system"` message after the block. Send the block back unchanged. `null` and `[]` sent back mean absent.

                - `BetaResponseToolAdditionBlock object`

                  An entry of a `compaction` block's `tool_changes`: a tool the
                  compacted range made available, as a reference to a `tools` entry or
                  MCP toolset, or as the tool definition in effect at the end of the
                  range, by value. Send it back unchanged.

                  - `type: "tool_addition"`

                    default: tool_addition

                  - `tool: BetaResponseToolChangeToolReference or BetaResponseToolChangeMCPToolReference or BetaResponseToolChangeMCPToolsetReference or BetaToolChangeToolDefinition`

                    The tool made available: a reference to a `tools` entry or MCP toolset, or a `tool_definition` carrying the definition by value.

                    - `BetaResponseToolChangeToolReference object`

                      Reference to a single tool, by the name the model uses to call it, as
                      a `compaction` block's `tool_changes` entry reports it: a tool
                      declared in `tools` or defined by an earlier `tool_addition` block.
                      Send it back unchanged with the block.

                      - `type: "tool_reference"`

                        default: tool_reference

                      - `name: string`

                    - `BetaResponseToolChangeMCPToolReference object`

                      Reference to a single MCP tool, by its server and its name on that
                      server, as a `compaction` block's `tool_changes` entry reports it.
                      Send it back unchanged with the block.

                      - `type: "mcp_tool_reference"`

                        default: mcp_tool_reference

                      - `name: string`

                      - `server_name: string`

                    - `BetaResponseToolChangeMCPToolsetReference object`

                      Reference to every tool in the named MCP server's toolset, as a
                      `compaction` block's `tool_changes` entry reports it. Send it back
                      unchanged with the block.

                      - `type: "mcp_toolset_reference"`

                        default: mcp_toolset_reference

                      - `server_name: string`

                    - `BetaToolChangeToolDefinition object`

                      A tool defined by value, as a `compaction` block's `tool_changes` entry
                      reports it: `definition` is the tool's definition as it was sent, in the
                      form of a `tools` entry, without `cache_control`. Send it back unchanged
                      with the block.

                      - `type: "tool_definition"`

                        default: tool_definition

                      - `definition: BetaResponseToolUnion`

                        - `BetaResponseTool object`

                          A custom tool definition, as sent.

                          - `type: optional "custom" or null`

                          - `input_schema: BetaResponseToolInputSchema`

                            [JSON schema](https://json-schema.org/draft/2020-12) for this tool's input.

                            This defines the shape of the `input` that your tool accepts and that the model will produce.

                            - `type: "object"`

                            - `properties: optional map[unknown] or null`

                            - `required: optional array of string or null`

                          - `name: string`

                            Name of the tool.

                            This is how the tool will be called by the model and in `tool_use` blocks.

                            minLength: 1, maxLength: 128, pattern: ^[a-zA-Z0-9_-]{1,128}$

                          - `allowed_callers: optional array of "direct" or "code_execution_20250825" or "code_execution_20260120" or "code_execution_20260521"`

                            - `"direct"`

                            - `"code_execution_20250825"`

                            - `"code_execution_20260120"`

                            - `"code_execution_20260521"`

                          - `defer_loading: optional boolean`

                            If true, tool will not be included in initial system prompt. Only loaded when returned via tool_reference from tool search.

                          - `description: optional string`

                            Description of what this tool does.

                            Tool descriptions should be as detailed as possible. The more information that the model has about what the tool is and how to use it, the better it will perform. You can use natural language descriptions to reinforce important aspects of the tool input JSON schema.

                          - `eager_input_streaming: optional boolean or null`

                            Enable eager input streaming for this tool. When true, tool input parameters will be streamed incrementally as they are generated, and types will be inferred on-the-fly rather than buffering the full JSON output. When false, streaming is disabled for this tool even if the fine-grained-tool-streaming beta is active. When null (default), uses the default behavior based on beta headers.

                          - `input_examples: optional array of map[unknown]`

                          - `strict: optional boolean`

                            When true, guarantees schema validation on tool names and inputs

                        - `BetaToolBash20241022 object`

                          - `type: "bash_20241022"`

                          - `name: "bash"`

                            Name of the tool.

                            This is how the tool will be called by the model and in `tool_use` blocks.

                          - `allowed_callers: optional array of "direct" or "code_execution_20250825" or "code_execution_20260120" or "code_execution_20260521"`

                            - `"direct"`

                            - `"code_execution_20250825"`

                            - `"code_execution_20260120"`

                            - `"code_execution_20260521"`

                          - `cache_control: optional BetaCacheControlEphemeral or null`

                            Create a cache control breakpoint at this content block.

                            - `type: "ephemeral"`

                            - `ttl: optional "5m" or "1h"`

                              The time-to-live for the cache control breakpoint.

                              This may be one the following values:

                              - `5m`: 5 minutes
                              - `1h`: 1 hour

                              Defaults to `5m`. See [prompt caching pricing](https://platform.claude.com/docs/en/build-with-claude/prompt-caching?sdk=http) for details.

                              - `"5m"`

                              - `"1h"`

                          - `defer_loading: optional boolean`

                            If true, tool will not be included in initial system prompt. Only loaded when returned via tool_reference from tool search.

                          - `input_examples: optional array of map[unknown]`

                          - `strict: optional boolean`

                            When true, guarantees schema validation on tool names and inputs

                        - `BetaToolBash20250124 object`

                          - `type: "bash_20250124"`

                          - `name: "bash"`

                            Name of the tool.

                            This is how the tool will be called by the model and in `tool_use` blocks.

                          - `allowed_callers: optional array of "direct" or "code_execution_20250825" or "code_execution_20260120" or "code_execution_20260521"`

                            - `"direct"`

                            - `"code_execution_20250825"`

                            - `"code_execution_20260120"`

                            - `"code_execution_20260521"`

                          - `cache_control: optional BetaCacheControlEphemeral or null`

                            Create a cache control breakpoint at this content block.

                          - `defer_loading: optional boolean`

                            If true, tool will not be included in initial system prompt. Only loaded when returned via tool_reference from tool search.

                          - `input_examples: optional array of map[unknown]`

                          - `strict: optional boolean`

                            When true, guarantees schema validation on tool names and inputs

                        - `BetaCodeExecutionTool20250522 object`

                          - `type: "code_execution_20250522"`

                          - `name: "code_execution"`

                            Name of the tool.

                            This is how the tool will be called by the model and in `tool_use` blocks.

                          - `allowed_callers: optional array of "direct" or "code_execution_20250825" or "code_execution_20260120" or "code_execution_20260521"`

                            - `"direct"`

                            - `"code_execution_20250825"`

                            - `"code_execution_20260120"`

                            - `"code_execution_20260521"`

                          - `cache_control: optional BetaCacheControlEphemeral or null`

                            Create a cache control breakpoint at this content block.

                          - `defer_loading: optional boolean`

                            If true, tool will not be included in initial system prompt. Only loaded when returned via tool_reference from tool search.

                          - `strict: optional boolean`

                            When true, guarantees schema validation on tool names and inputs

                        - `BetaCodeExecutionTool20250825 object`

                          - `type: "code_execution_20250825"`

                          - `name: "code_execution"`

                            Name of the tool.

                            This is how the tool will be called by the model and in `tool_use` blocks.

                          - `allowed_callers: optional array of "direct" or "code_execution_20250825" or "code_execution_20260120" or "code_execution_20260521"`

                            - `"direct"`

                            - `"code_execution_20250825"`

                            - `"code_execution_20260120"`

                            - `"code_execution_20260521"`

                          - `cache_control: optional BetaCacheControlEphemeral or null`

                            Create a cache control breakpoint at this content block.

                          - `defer_loading: optional boolean`

                            If true, tool will not be included in initial system prompt. Only loaded when returned via tool_reference from tool search.

                          - `strict: optional boolean`

                            When true, guarantees schema validation on tool names and inputs

                        - `BetaCodeExecutionTool20260120 object`

                          A `tools` entry for the code execution tool, version `code_execution_20260120`. It adds REPL state persistence to version `code_execution_20250825`.

                          REPL state persistence applies with programmatic tool calling. With it, the Python interpreter state, such as variable bindings, persists across requests that reuse the container.

                          See the [code execution tool guide](https://platform.claude.com/docs/en/agents-and-tools/tool-use/code-execution-tool?sdk=http#tool-versions) to learn what each tool version adds.

                          - `type: "code_execution_20260120"`

                          - `name: "code_execution"`

                            Name of the tool.

                            This is how the tool will be called by the model and in `tool_use` blocks.

                          - `allowed_callers: optional array of "direct" or "code_execution_20250825" or "code_execution_20260120" or "code_execution_20260521"`

                            - `"direct"`

                            - `"code_execution_20250825"`

                            - `"code_execution_20260120"`

                            - `"code_execution_20260521"`

                          - `cache_control: optional BetaCacheControlEphemeral or null`

                            Create a cache control breakpoint at this content block.

                          - `defer_loading: optional boolean`

                            If true, tool will not be included in initial system prompt. Only loaded when returned via tool_reference from tool search.

                          - `strict: optional boolean`

                            When true, guarantees schema validation on tool names and inputs

                        - `BetaCodeExecutionTool20260521 object`

                          Code execution tool with REPL state persistence.

                          - `type: "code_execution_20260521"`

                          - `name: "code_execution"`

                            Name of the tool.

                            This is how the tool will be called by the model and in `tool_use` blocks.

                          - `allowed_callers: optional array of "direct" or "code_execution_20250825" or "code_execution_20260120" or "code_execution_20260521"`

                            - `"direct"`

                            - `"code_execution_20250825"`

                            - `"code_execution_20260120"`

                            - `"code_execution_20260521"`

                          - `cache_control: optional BetaCacheControlEphemeral or null`

                            Create a cache control breakpoint at this content block.

                          - `defer_loading: optional boolean`

                            If true, tool will not be included in initial system prompt. Only loaded when returned via tool_reference from tool search.

                          - `strict: optional boolean`

                            When true, guarantees schema validation on tool names and inputs

                        - `BetaBrowserToolset20260801 object`

                          The browser toolset: a single `tools[]` entry (carrying no
                          `name`) that declares the browser tool family. The model is served
                          the family's tool with any members disabled via `configs` removed
                          from its schema.

                          - `type: "browser_toolset_20260801"`

                          - `cache_control: optional BetaCacheControlEphemeral or null`

                            Create a cache control breakpoint at this content block.

                          - `configs: optional BetaBrowserToolsetConfigs or null`

                            Sparse per-member overrides, keyed by member name. Absent, null, and {} are equivalent; a member's defaults apply wherever its key is absent.

                            - `type: optional BetaBrowserTypeConfig or null`

                              `type`'s config overrides.

                              - `defer_loading: optional boolean or null`

                                Defer loading for this member. Must resolve to the same value on every enabled member of the toolset.

                              - `enabled: optional boolean or null`

                                Whether this member is offered to the model. Default is per member, per the toolset's documentation. A member whose enabled resolves false is withheld from the served schema.

                            - `close_tab: optional BetaBrowserCloseTabConfig or null`

                              `close_tab`'s config overrides.

                              - `defer_loading: optional boolean or null`

                                Defer loading for this member. Must resolve to the same value on every enabled member of the toolset.

                              - `enabled: optional boolean or null`

                                Whether this member is offered to the model. Default is per member, per the toolset's documentation. A member whose enabled resolves false is withheld from the served schema.

                            - `double_click: optional BetaBrowserDoubleClickConfig or null`

                              `double_click`'s config overrides.

                              - `defer_loading: optional boolean or null`

                                Defer loading for this member. Must resolve to the same value on every enabled member of the toolset.

                              - `enabled: optional boolean or null`

                                Whether this member is offered to the model. Default is per member, per the toolset's documentation. A member whose enabled resolves false is withheld from the served schema.

                            - `file_upload: optional BetaBrowserFileUploadConfig or null`

                              `file_upload`'s config overrides.

                              - `defer_loading: optional boolean or null`

                                Defer loading for this member. Must resolve to the same value on every enabled member of the toolset.

                              - `enabled: optional boolean or null`

                                Whether this member is offered to the model. Default is per member, per the toolset's documentation. A member whose enabled resolves false is withheld from the served schema.

                            - `find: optional BetaBrowserFindConfig or null`

                              `find`'s config overrides.

                              - `defer_loading: optional boolean or null`

                                Defer loading for this member. Must resolve to the same value on every enabled member of the toolset.

                              - `enabled: optional boolean or null`

                                Whether this member is offered to the model. Default is per member, per the toolset's documentation. A member whose enabled resolves false is withheld from the served schema.

                            - `form_input: optional BetaBrowserFormInputConfig or null`

                              `form_input`'s config overrides.

                              - `defer_loading: optional boolean or null`

                                Defer loading for this member. Must resolve to the same value on every enabled member of the toolset.

                              - `enabled: optional boolean or null`

                                Whether this member is offered to the model. Default is per member, per the toolset's documentation. A member whose enabled resolves false is withheld from the served schema.

                            - `get_page_text: optional BetaBrowserGetPageTextConfig or null`

                              `get_page_text`'s config overrides.

                              - `defer_loading: optional boolean or null`

                                Defer loading for this member. Must resolve to the same value on every enabled member of the toolset.

                              - `enabled: optional boolean or null`

                                Whether this member is offered to the model. Default is per member, per the toolset's documentation. A member whose enabled resolves false is withheld from the served schema.

                            - `hold_key: optional BetaBrowserHoldKeyConfig or null`

                              `hold_key`'s config overrides.

                              - `defer_loading: optional boolean or null`

                                Defer loading for this member. Must resolve to the same value on every enabled member of the toolset.

                              - `enabled: optional boolean or null`

                                Whether this member is offered to the model. Default is per member, per the toolset's documentation. A member whose enabled resolves false is withheld from the served schema.

                            - `hover: optional BetaBrowserHoverConfig or null`

                              `hover`'s config overrides.

                              - `defer_loading: optional boolean or null`

                                Defer loading for this member. Must resolve to the same value on every enabled member of the toolset.

                              - `enabled: optional boolean or null`

                                Whether this member is offered to the model. Default is per member, per the toolset's documentation. A member whose enabled resolves false is withheld from the served schema.

                            - `javascript_exec: optional BetaBrowserJavaScriptExecConfig or null`

                              `javascript_exec`'s config overrides.

                              - `defer_loading: optional boolean or null`

                                Defer loading for this member. Must resolve to the same value on every enabled member of the toolset.

                              - `enabled: optional boolean or null`

                                Whether this member is offered to the model. Default is per member, per the toolset's documentation. A member whose enabled resolves false is withheld from the served schema.

                            - `key: optional BetaBrowserKeyConfig or null`

                              `key`'s config overrides.

                              - `defer_loading: optional boolean or null`

                                Defer loading for this member. Must resolve to the same value on every enabled member of the toolset.

                              - `enabled: optional boolean or null`

                                Whether this member is offered to the model. Default is per member, per the toolset's documentation. A member whose enabled resolves false is withheld from the served schema.

                            - `left_click: optional BetaBrowserLeftClickConfig or null`

                              `left_click`'s config overrides.

                              - `defer_loading: optional boolean or null`

                                Defer loading for this member. Must resolve to the same value on every enabled member of the toolset.

                              - `enabled: optional boolean or null`

                                Whether this member is offered to the model. Default is per member, per the toolset's documentation. A member whose enabled resolves false is withheld from the served schema.

                            - `left_click_drag: optional BetaBrowserLeftClickDragConfig or null`

                              `left_click_drag`'s config overrides.

                              - `defer_loading: optional boolean or null`

                                Defer loading for this member. Must resolve to the same value on every enabled member of the toolset.

                              - `enabled: optional boolean or null`

                                Whether this member is offered to the model. Default is per member, per the toolset's documentation. A member whose enabled resolves false is withheld from the served schema.

                            - `left_mouse_down: optional BetaBrowserLeftMouseDownConfig or null`

                              `left_mouse_down`'s config overrides.

                              - `defer_loading: optional boolean or null`

                                Defer loading for this member. Must resolve to the same value on every enabled member of the toolset.

                              - `enabled: optional boolean or null`

                                Whether this member is offered to the model. Default is per member, per the toolset's documentation. A member whose enabled resolves false is withheld from the served schema.

                            - `left_mouse_up: optional BetaBrowserLeftMouseUpConfig or null`

                              `left_mouse_up`'s config overrides.

                              - `defer_loading: optional boolean or null`

                                Defer loading for this member. Must resolve to the same value on every enabled member of the toolset.

                              - `enabled: optional boolean or null`

                                Whether this member is offered to the model. Default is per member, per the toolset's documentation. A member whose enabled resolves false is withheld from the served schema.

                            - `list_tabs: optional BetaBrowserListTabsConfig or null`

                              `list_tabs`'s config overrides.

                              - `defer_loading: optional boolean or null`

                                Defer loading for this member. Must resolve to the same value on every enabled member of the toolset.

                              - `enabled: optional boolean or null`

                                Whether this member is offered to the model. Default is per member, per the toolset's documentation. A member whose enabled resolves false is withheld from the served schema.

                            - `middle_click: optional BetaBrowserMiddleClickConfig or null`

                              `middle_click`'s config overrides.

                              - `defer_loading: optional boolean or null`

                                Defer loading for this member. Must resolve to the same value on every enabled member of the toolset.

                              - `enabled: optional boolean or null`

                                Whether this member is offered to the model. Default is per member, per the toolset's documentation. A member whose enabled resolves false is withheld from the served schema.

                            - `mouse_move: optional BetaBrowserMouseMoveConfig or null`

                              `mouse_move`'s config overrides.

                              - `defer_loading: optional boolean or null`

                                Defer loading for this member. Must resolve to the same value on every enabled member of the toolset.

                              - `enabled: optional boolean or null`

                                Whether this member is offered to the model. Default is per member, per the toolset's documentation. A member whose enabled resolves false is withheld from the served schema.

                            - `navigate: optional BetaBrowserNavigateConfig or null`

                              `navigate`'s config overrides.

                              - `defer_loading: optional boolean or null`

                                Defer loading for this member. Must resolve to the same value on every enabled member of the toolset.

                              - `enabled: optional boolean or null`

                                Whether this member is offered to the model. Default is per member, per the toolset's documentation. A member whose enabled resolves false is withheld from the served schema.

                            - `new_tab: optional BetaBrowserNewTabConfig or null`

                              `new_tab`'s config overrides.

                              - `defer_loading: optional boolean or null`

                                Defer loading for this member. Must resolve to the same value on every enabled member of the toolset.

                              - `enabled: optional boolean or null`

                                Whether this member is offered to the model. Default is per member, per the toolset's documentation. A member whose enabled resolves false is withheld from the served schema.

                            - `read_console: optional BetaBrowserReadConsoleConfig or null`

                              `read_console`'s config overrides.

                              - `defer_loading: optional boolean or null`

                                Defer loading for this member. Must resolve to the same value on every enabled member of the toolset.

                              - `enabled: optional boolean or null`

                                Whether this member is offered to the model. Default is per member, per the toolset's documentation. A member whose enabled resolves false is withheld from the served schema.

                            - `read_network: optional BetaBrowserReadNetworkConfig or null`

                              `read_network`'s config overrides.

                              - `defer_loading: optional boolean or null`

                                Defer loading for this member. Must resolve to the same value on every enabled member of the toolset.

                              - `enabled: optional boolean or null`

                                Whether this member is offered to the model. Default is per member, per the toolset's documentation. A member whose enabled resolves false is withheld from the served schema.

                            - `read_page: optional BetaBrowserReadPageConfig or null`

                              `read_page`'s config overrides.

                              - `defer_loading: optional boolean or null`

                                Defer loading for this member. Must resolve to the same value on every enabled member of the toolset.

                              - `enabled: optional boolean or null`

                                Whether this member is offered to the model. Default is per member, per the toolset's documentation. A member whose enabled resolves false is withheld from the served schema.

                            - `right_click: optional BetaBrowserRightClickConfig or null`

                              `right_click`'s config overrides.

                              - `defer_loading: optional boolean or null`

                                Defer loading for this member. Must resolve to the same value on every enabled member of the toolset.

                              - `enabled: optional boolean or null`

                                Whether this member is offered to the model. Default is per member, per the toolset's documentation. A member whose enabled resolves false is withheld from the served schema.

                            - `screenshot: optional BetaBrowserScreenshotConfig or null`

                              `screenshot`'s config overrides.

                              - `defer_loading: optional boolean or null`

                                Defer loading for this member. Must resolve to the same value on every enabled member of the toolset.

                              - `enabled: optional boolean or null`

                                Whether this member is offered to the model. Default is per member, per the toolset's documentation. A member whose enabled resolves false is withheld from the served schema.

                            - `scroll: optional BetaBrowserScrollConfig or null`

                              `scroll`'s config overrides.

                              - `defer_loading: optional boolean or null`

                                Defer loading for this member. Must resolve to the same value on every enabled member of the toolset.

                              - `enabled: optional boolean or null`

                                Whether this member is offered to the model. Default is per member, per the toolset's documentation. A member whose enabled resolves false is withheld from the served schema.

                            - `scroll_to: optional BetaBrowserScrollToConfig or null`

                              `scroll_to`'s config overrides.

                              - `defer_loading: optional boolean or null`

                                Defer loading for this member. Must resolve to the same value on every enabled member of the toolset.

                              - `enabled: optional boolean or null`

                                Whether this member is offered to the model. Default is per member, per the toolset's documentation. A member whose enabled resolves false is withheld from the served schema.

                            - `switch_tab: optional BetaBrowserSwitchTabConfig or null`

                              `switch_tab`'s config overrides.

                              - `defer_loading: optional boolean or null`

                                Defer loading for this member. Must resolve to the same value on every enabled member of the toolset.

                              - `enabled: optional boolean or null`

                                Whether this member is offered to the model. Default is per member, per the toolset's documentation. A member whose enabled resolves false is withheld from the served schema.

                            - `triple_click: optional BetaBrowserTripleClickConfig or null`

                              `triple_click`'s config overrides.

                              - `defer_loading: optional boolean or null`

                                Defer loading for this member. Must resolve to the same value on every enabled member of the toolset.

                              - `enabled: optional boolean or null`

                                Whether this member is offered to the model. Default is per member, per the toolset's documentation. A member whose enabled resolves false is withheld from the served schema.

                            - `wait: optional BetaBrowserWaitConfig or null`

                              `wait`'s config overrides.

                              - `defer_loading: optional boolean or null`

                                Defer loading for this member. Must resolve to the same value on every enabled member of the toolset.

                              - `enabled: optional boolean or null`

                                Whether this member is offered to the model. Default is per member, per the toolset's documentation. A member whose enabled resolves false is withheld from the served schema.

                            - `zoom: optional BetaBrowserZoomConfig or null`

                              `zoom`'s config overrides.

                              - `defer_loading: optional boolean or null`

                                Defer loading for this member. Must resolve to the same value on every enabled member of the toolset.

                              - `enabled: optional boolean or null`

                                Whether this member is offered to the model. Default is per member, per the toolset's documentation. A member whose enabled resolves false is withheld from the served schema.

                        - `BetaToolComputerUse20241022 object`

                          - `type: "computer_20241022"`

                          - `display_height_px: number`

                            The height of the display in pixels.

                            minimum: 1

                          - `display_width_px: number`

                            The width of the display in pixels.

                            minimum: 1

                          - `name: "computer"`

                            Name of the tool.

                            This is how the tool will be called by the model and in `tool_use` blocks.

                          - `allowed_callers: optional array of "direct" or "code_execution_20250825" or "code_execution_20260120" or "code_execution_20260521"`

                            - `"direct"`

                            - `"code_execution_20250825"`

                            - `"code_execution_20260120"`

                            - `"code_execution_20260521"`

                          - `cache_control: optional BetaCacheControlEphemeral or null`

                            Create a cache control breakpoint at this content block.

                          - `defer_loading: optional boolean`

                            If true, tool will not be included in initial system prompt. Only loaded when returned via tool_reference from tool search.

                          - `display_number: optional number or null`

                            The X11 display number (e.g. 0, 1) for the display.

                            minimum: 0

                          - `input_examples: optional array of map[unknown]`

                          - `strict: optional boolean`

                            When true, guarantees schema validation on tool names and inputs

                        - `BetaMemoryTool20250818 object`

                          - `type: "memory_20250818"`

                          - `name: "memory"`

                            Name of the tool.

                            This is how the tool will be called by the model and in `tool_use` blocks.

                          - `allowed_callers: optional array of "direct" or "code_execution_20250825" or "code_execution_20260120" or "code_execution_20260521"`

                            - `"direct"`

                            - `"code_execution_20250825"`

                            - `"code_execution_20260120"`

                            - `"code_execution_20260521"`

                          - `cache_control: optional BetaCacheControlEphemeral or null`

                            Create a cache control breakpoint at this content block.

                          - `defer_loading: optional boolean`

                            If true, tool will not be included in initial system prompt. Only loaded when returned via tool_reference from tool search.

                          - `input_examples: optional array of map[unknown]`

                          - `strict: optional boolean`

                            When true, guarantees schema validation on tool names and inputs

                        - `BetaToolComputerUse20250124 object`

                          - `type: "computer_20250124"`

                          - `display_height_px: number`

                            The height of the display in pixels.

                            minimum: 1

                          - `display_width_px: number`

                            The width of the display in pixels.

                            minimum: 1

                          - `name: "computer"`

                            Name of the tool.

                            This is how the tool will be called by the model and in `tool_use` blocks.

                          - `allowed_callers: optional array of "direct" or "code_execution_20250825" or "code_execution_20260120" or "code_execution_20260521"`

                            - `"direct"`

                            - `"code_execution_20250825"`

                            - `"code_execution_20260120"`

                            - `"code_execution_20260521"`

                          - `cache_control: optional BetaCacheControlEphemeral or null`

                            Create a cache control breakpoint at this content block.

                          - `defer_loading: optional boolean`

                            If true, tool will not be included in initial system prompt. Only loaded when returned via tool_reference from tool search.

                          - `display_number: optional number or null`

                            The X11 display number (e.g. 0, 1) for the display.

                            minimum: 0

                          - `input_examples: optional array of map[unknown]`

                          - `strict: optional boolean`

                            When true, guarantees schema validation on tool names and inputs

                        - `BetaToolTextEditor20241022 object`

                          - `type: "text_editor_20241022"`

                          - `name: "str_replace_editor"`

                            Name of the tool.

                            This is how the tool will be called by the model and in `tool_use` blocks.

                          - `allowed_callers: optional array of "direct" or "code_execution_20250825" or "code_execution_20260120" or "code_execution_20260521"`

                            - `"direct"`

                            - `"code_execution_20250825"`

                            - `"code_execution_20260120"`

                            - `"code_execution_20260521"`

                          - `cache_control: optional BetaCacheControlEphemeral or null`

                            Create a cache control breakpoint at this content block.

                          - `defer_loading: optional boolean`

                            If true, tool will not be included in initial system prompt. Only loaded when returned via tool_reference from tool search.

                          - `input_examples: optional array of map[unknown]`

                          - `strict: optional boolean`

                            When true, guarantees schema validation on tool names and inputs

                        - `BetaToolComputerUse20251124 object`

                          - `type: "computer_20251124"`

                          - `display_height_px: number`

                            The height of the display in pixels.

                            minimum: 1

                          - `display_width_px: number`

                            The width of the display in pixels.

                            minimum: 1

                          - `name: "computer"`

                            Name of the tool.

                            This is how the tool will be called by the model and in `tool_use` blocks.

                          - `allowed_callers: optional array of "direct" or "code_execution_20250825" or "code_execution_20260120" or "code_execution_20260521"`

                            - `"direct"`

                            - `"code_execution_20250825"`

                            - `"code_execution_20260120"`

                            - `"code_execution_20260521"`

                          - `cache_control: optional BetaCacheControlEphemeral or null`

                            Create a cache control breakpoint at this content block.

                          - `defer_loading: optional boolean`

                            If true, tool will not be included in initial system prompt. Only loaded when returned via tool_reference from tool search.

                          - `display_number: optional number or null`

                            The X11 display number (e.g. 0, 1) for the display.

                            minimum: 0

                          - `enable_zoom: optional boolean`

                            Whether to enable an action to take a zoomed-in screenshot of the screen.

                          - `input_examples: optional array of map[unknown]`

                          - `strict: optional boolean`

                            When true, guarantees schema validation on tool names and inputs

                        - `BetaComputerToolset20260801 object`

                          The computer toolset: a single `tools[]` entry (carrying no
                          `name`) that declares the computer tool family. The model is
                          served the family's tool with any members disabled via `configs`
                          removed from its schema. Every member is enabled by default, zoom
                          included. The single-tool options `display_number` and
                          `enable_zoom` are not fields of a toolset entry — it carries only
                          `type`, `configs`, and `cache_control`; zoom is controlled
                          via `configs.zoom.enabled`.

                          - `type: "computer_toolset_20260801"`

                          - `cache_control: optional BetaCacheControlEphemeral or null`

                            Create a cache control breakpoint at this content block.

                          - `configs: optional BetaComputerToolsetConfigs or null`

                            Sparse per-member overrides, keyed by member name. Absent, null, and {} are equivalent; a member's defaults apply wherever its key is absent.

                            - `type: optional BetaComputerTypeConfig or null`

                              `type`'s config overrides.

                              - `defer_loading: optional boolean or null`

                                Defer loading for this member. Must resolve to the same value on every enabled member of the toolset.

                              - `enabled: optional boolean or null`

                                Whether this member is offered to the model. Default is per member, per the toolset's documentation. A member whose enabled resolves false is withheld from the served schema.

                            - `cursor_position: optional BetaComputerCursorPositionConfig or null`

                              `cursor_position`'s config overrides.

                              - `defer_loading: optional boolean or null`

                                Defer loading for this member. Must resolve to the same value on every enabled member of the toolset.

                              - `enabled: optional boolean or null`

                                Whether this member is offered to the model. Default is per member, per the toolset's documentation. A member whose enabled resolves false is withheld from the served schema.

                            - `double_click: optional BetaComputerDoubleClickConfig or null`

                              `double_click`'s config overrides.

                              - `defer_loading: optional boolean or null`

                                Defer loading for this member. Must resolve to the same value on every enabled member of the toolset.

                              - `enabled: optional boolean or null`

                                Whether this member is offered to the model. Default is per member, per the toolset's documentation. A member whose enabled resolves false is withheld from the served schema.

                            - `hold_key: optional BetaComputerHoldKeyConfig or null`

                              `hold_key`'s config overrides.

                              - `defer_loading: optional boolean or null`

                                Defer loading for this member. Must resolve to the same value on every enabled member of the toolset.

                              - `enabled: optional boolean or null`

                                Whether this member is offered to the model. Default is per member, per the toolset's documentation. A member whose enabled resolves false is withheld from the served schema.

                            - `key: optional BetaComputerKeyConfig or null`

                              `key`'s config overrides.

                              - `defer_loading: optional boolean or null`

                                Defer loading for this member. Must resolve to the same value on every enabled member of the toolset.

                              - `enabled: optional boolean or null`

                                Whether this member is offered to the model. Default is per member, per the toolset's documentation. A member whose enabled resolves false is withheld from the served schema.

                            - `left_click: optional BetaComputerLeftClickConfig or null`

                              `left_click`'s config overrides.

                              - `defer_loading: optional boolean or null`

                                Defer loading for this member. Must resolve to the same value on every enabled member of the toolset.

                              - `enabled: optional boolean or null`

                                Whether this member is offered to the model. Default is per member, per the toolset's documentation. A member whose enabled resolves false is withheld from the served schema.

                            - `left_click_drag: optional BetaComputerLeftClickDragConfig or null`

                              `left_click_drag`'s config overrides.

                              - `defer_loading: optional boolean or null`

                                Defer loading for this member. Must resolve to the same value on every enabled member of the toolset.

                              - `enabled: optional boolean or null`

                                Whether this member is offered to the model. Default is per member, per the toolset's documentation. A member whose enabled resolves false is withheld from the served schema.

                            - `left_mouse_down: optional BetaComputerLeftMouseDownConfig or null`

                              `left_mouse_down`'s config overrides.

                              - `defer_loading: optional boolean or null`

                                Defer loading for this member. Must resolve to the same value on every enabled member of the toolset.

                              - `enabled: optional boolean or null`

                                Whether this member is offered to the model. Default is per member, per the toolset's documentation. A member whose enabled resolves false is withheld from the served schema.

                            - `left_mouse_up: optional BetaComputerLeftMouseUpConfig or null`

                              `left_mouse_up`'s config overrides.

                              - `defer_loading: optional boolean or null`

                                Defer loading for this member. Must resolve to the same value on every enabled member of the toolset.

                              - `enabled: optional boolean or null`

                                Whether this member is offered to the model. Default is per member, per the toolset's documentation. A member whose enabled resolves false is withheld from the served schema.

                            - `middle_click: optional BetaComputerMiddleClickConfig or null`

                              `middle_click`'s config overrides.

                              - `defer_loading: optional boolean or null`

                                Defer loading for this member. Must resolve to the same value on every enabled member of the toolset.

                              - `enabled: optional boolean or null`

                                Whether this member is offered to the model. Default is per member, per the toolset's documentation. A member whose enabled resolves false is withheld from the served schema.

                            - `mouse_move: optional BetaComputerMouseMoveConfig or null`

                              `mouse_move`'s config overrides.

                              - `defer_loading: optional boolean or null`

                                Defer loading for this member. Must resolve to the same value on every enabled member of the toolset.

                              - `enabled: optional boolean or null`

                                Whether this member is offered to the model. Default is per member, per the toolset's documentation. A member whose enabled resolves false is withheld from the served schema.

                            - `right_click: optional BetaComputerRightClickConfig or null`

                              `right_click`'s config overrides.

                              - `defer_loading: optional boolean or null`

                                Defer loading for this member. Must resolve to the same value on every enabled member of the toolset.

                              - `enabled: optional boolean or null`

                                Whether this member is offered to the model. Default is per member, per the toolset's documentation. A member whose enabled resolves false is withheld from the served schema.

                            - `screenshot: optional BetaComputerScreenshotConfig or null`

                              `screenshot`'s config overrides.

                              - `defer_loading: optional boolean or null`

                                Defer loading for this member. Must resolve to the same value on every enabled member of the toolset.

                              - `enabled: optional boolean or null`

                                Whether this member is offered to the model. Default is per member, per the toolset's documentation. A member whose enabled resolves false is withheld from the served schema.

                            - `scroll: optional BetaComputerScrollConfig or null`

                              `scroll`'s config overrides.

                              - `defer_loading: optional boolean or null`

                                Defer loading for this member. Must resolve to the same value on every enabled member of the toolset.

                              - `enabled: optional boolean or null`

                                Whether this member is offered to the model. Default is per member, per the toolset's documentation. A member whose enabled resolves false is withheld from the served schema.

                            - `triple_click: optional BetaComputerTripleClickConfig or null`

                              `triple_click`'s config overrides.

                              - `defer_loading: optional boolean or null`

                                Defer loading for this member. Must resolve to the same value on every enabled member of the toolset.

                              - `enabled: optional boolean or null`

                                Whether this member is offered to the model. Default is per member, per the toolset's documentation. A member whose enabled resolves false is withheld from the served schema.

                            - `wait: optional BetaComputerWaitConfig or null`

                              `wait`'s config overrides.

                              - `defer_loading: optional boolean or null`

                                Defer loading for this member. Must resolve to the same value on every enabled member of the toolset.

                              - `enabled: optional boolean or null`

                                Whether this member is offered to the model. Default is per member, per the toolset's documentation. A member whose enabled resolves false is withheld from the served schema.

                            - `zoom: optional BetaComputerZoomConfig or null`

                              `zoom`'s config overrides.

                              - `defer_loading: optional boolean or null`

                                Defer loading for this member. Must resolve to the same value on every enabled member of the toolset.

                              - `enabled: optional boolean or null`

                                Whether this member is offered to the model. Default is per member, per the toolset's documentation. A member whose enabled resolves false is withheld from the served schema.

                        - `BetaToolTextEditor20250124 object`

                          - `type: "text_editor_20250124"`

                          - `name: "str_replace_editor"`

                            Name of the tool.

                            This is how the tool will be called by the model and in `tool_use` blocks.

                          - `allowed_callers: optional array of "direct" or "code_execution_20250825" or "code_execution_20260120" or "code_execution_20260521"`

                            - `"direct"`

                            - `"code_execution_20250825"`

                            - `"code_execution_20260120"`

                            - `"code_execution_20260521"`

                          - `cache_control: optional BetaCacheControlEphemeral or null`

                            Create a cache control breakpoint at this content block.

                          - `defer_loading: optional boolean`

                            If true, tool will not be included in initial system prompt. Only loaded when returned via tool_reference from tool search.

                          - `input_examples: optional array of map[unknown]`

                          - `strict: optional boolean`

                            When true, guarantees schema validation on tool names and inputs

                        - `BetaToolTextEditor20250429 object`

                          - `type: "text_editor_20250429"`

                          - `name: "str_replace_based_edit_tool"`

                            Name of the tool.

                            This is how the tool will be called by the model and in `tool_use` blocks.

                          - `allowed_callers: optional array of "direct" or "code_execution_20250825" or "code_execution_20260120" or "code_execution_20260521"`

                            - `"direct"`

                            - `"code_execution_20250825"`

                            - `"code_execution_20260120"`

                            - `"code_execution_20260521"`

                          - `cache_control: optional BetaCacheControlEphemeral or null`

                            Create a cache control breakpoint at this content block.

                          - `defer_loading: optional boolean`

                            If true, tool will not be included in initial system prompt. Only loaded when returned via tool_reference from tool search.

                          - `input_examples: optional array of map[unknown]`

                          - `strict: optional boolean`

                            When true, guarantees schema validation on tool names and inputs

                        - `BetaToolTextEditor20250728 object`

                          - `type: "text_editor_20250728"`

                          - `name: "str_replace_based_edit_tool"`

                            Name of the tool.

                            This is how the tool will be called by the model and in `tool_use` blocks.

                          - `allowed_callers: optional array of "direct" or "code_execution_20250825" or "code_execution_20260120" or "code_execution_20260521"`

                            - `"direct"`

                            - `"code_execution_20250825"`

                            - `"code_execution_20260120"`

                            - `"code_execution_20260521"`

                          - `cache_control: optional BetaCacheControlEphemeral or null`

                            Create a cache control breakpoint at this content block.

                          - `defer_loading: optional boolean`

                            If true, tool will not be included in initial system prompt. Only loaded when returned via tool_reference from tool search.

                          - `input_examples: optional array of map[unknown]`

                          - `max_characters: optional number or null`

                            Maximum number of characters to display when viewing a file. If not specified, defaults to displaying the full file.

                            minimum: 1

                          - `strict: optional boolean`

                            When true, guarantees schema validation on tool names and inputs

                        - `BetaWebSearchTool20250305 object`

                          - `type: "web_search_20250305"`

                          - `name: "web_search"`

                            Name of the tool.

                            This is how the tool will be called by the model and in `tool_use` blocks.

                          - `allowed_callers: optional array of "direct" or "code_execution_20250825" or "code_execution_20260120" or "code_execution_20260521"`

                            - `"direct"`

                            - `"code_execution_20250825"`

                            - `"code_execution_20260120"`

                            - `"code_execution_20260521"`

                          - `allowed_domains: optional array of string or null`

                            If provided, only these domains will be included in results. Cannot be used alongside `blocked_domains`.

                          - `blocked_domains: optional array of string or null`

                            If provided, these domains will never appear in results. Cannot be used alongside `allowed_domains`.

                          - `cache_control: optional BetaCacheControlEphemeral or null`

                            Create a cache control breakpoint at this content block.

                          - `defer_loading: optional boolean`

                            If true, tool will not be included in initial system prompt. Only loaded when returned via tool_reference from tool search.

                          - `max_uses: optional number or null`

                            Maximum number of times the tool can be used in the API request.

                            minimum: 1

                          - `strict: optional boolean`

                            When true, guarantees schema validation on tool names and inputs

                          - `user_location: optional BetaUserLocation or null`

                            Parameters for the user's location. Used to provide more relevant search results.

                            - `type: "approximate"`

                            - `city: optional string or null`

                              The city of the user.

                              minLength: 1, maxLength: 255

                            - `country: optional string or null`

                              The two letter [ISO country code](https://en.wikipedia.org/wiki/ISO_3166-1_alpha-2) of the user.

                              minLength: 2, maxLength: 2

                            - `region: optional string or null`

                              The region of the user.

                              minLength: 1, maxLength: 255

                            - `timezone: optional string or null`

                              The [IANA timezone](https://nodatime.org/TimeZones) of the user.

                              minLength: 1, maxLength: 255

                        - `BetaWebFetchTool20250910 object`

                          - `type: "web_fetch_20250910"`

                          - `name: "web_fetch"`

                            Name of the tool.

                            This is how the tool will be called by the model and in `tool_use` blocks.

                          - `allowed_callers: optional array of "direct" or "code_execution_20250825" or "code_execution_20260120" or "code_execution_20260521"`

                            - `"direct"`

                            - `"code_execution_20250825"`

                            - `"code_execution_20260120"`

                            - `"code_execution_20260521"`

                          - `allowed_domains: optional array of string or null`

                            List of domains to allow fetching from

                          - `blocked_domains: optional array of string or null`

                            List of domains to block fetching from

                          - `cache_control: optional BetaCacheControlEphemeral or null`

                            Create a cache control breakpoint at this content block.

                          - `citations: optional BetaCitationsConfigParam or null`

                            Citations configuration for fetched documents. Citations are disabled by default.

                            - `enabled: optional boolean`

                          - `defer_loading: optional boolean`

                            If true, tool will not be included in initial system prompt. Only loaded when returned via tool_reference from tool search.

                          - `max_content_tokens: optional number or null`

                            Maximum number of tokens used by including web page text content in the context. The limit is approximate and does not apply to binary content such as PDFs.

                            minimum: 1

                          - `max_uses: optional number or null`

                            Maximum number of times the tool can be used in the API request.

                            minimum: 1

                          - `strict: optional boolean`

                            When true, guarantees schema validation on tool names and inputs

                          - `url_sources: optional BetaWebFetchURLSources or null`

                            Which sources contribute to the set of URLs the tool may fetch. Omitted means every source.

                            - `client_tool_results: optional BetaWebFetchURLSourceAll or BetaWebFetchURLSourceNone or BetaWebFetchURLSourceOnly or BetaWebFetchURLSourceExcept`

                              Which client tools' results contribute fetchable URLs: "all", "none", or an only or except list of client tool names from tools[].

                              - `BetaWebFetchURLSourceAll object`

                                The `url_sources` variant under which a source contributes in
                                full: every result of the tool filter's source, or all user input.

                                - `type: "all"`

                              - `BetaWebFetchURLSourceNone object`

                                The `url_sources` variant under which a source contributes nothing:
                                no result of the tool filter's source, or no user input.

                                - `type: "none"`

                              - `BetaWebFetchURLSourceOnly object`

                                The tool filter variant under which only the named tools' results
                                contribute.

                                - `type: "only"`

                                - `tools: array of BetaWebFetchURLSourceToolReference`

                                  - `type: "tool_reference"`

                                  - `name: string`

                              - `BetaWebFetchURLSourceExcept object`

                                The tool filter variant under which every result but the named
                                tools' contributes.

                                - `type: "except"`

                                - `tools: array of BetaWebFetchURLSourceToolReference`

                                  - `type: "tool_reference"`

                                  - `name: string`

                            - `server_tool_results: optional BetaWebFetchURLSourceAll or BetaWebFetchURLSourceNone or BetaWebFetchURLSourceOnly or BetaWebFetchURLSourceExcept`

                              Which server tools' results contribute fetchable URLs: "all", "none", or an only or except list of server tool names from tools[]; only web_search and web_fetch results ever contribute.

                              - `BetaWebFetchURLSourceAll object`

                                The `url_sources` variant under which a source contributes in
                                full: every result of the tool filter's source, or all user input.

                              - `BetaWebFetchURLSourceNone object`

                                The `url_sources` variant under which a source contributes nothing:
                                no result of the tool filter's source, or no user input.

                              - `BetaWebFetchURLSourceOnly object`

                                The tool filter variant under which only the named tools' results
                                contribute.

                              - `BetaWebFetchURLSourceExcept object`

                                The tool filter variant under which every result but the named
                                tools' contributes.

                            - `user_input: optional BetaWebFetchURLSourceAll or BetaWebFetchURLSourceNone`

                              Whether URLs in user messages are fetchable: "all" or "none".

                              - `BetaWebFetchURLSourceAll object`

                                The `url_sources` variant under which a source contributes in
                                full: every result of the tool filter's source, or all user input.

                              - `BetaWebFetchURLSourceNone object`

                                The `url_sources` variant under which a source contributes nothing:
                                no result of the tool filter's source, or no user input.

                        - `BetaWebSearchTool20260209 object`

                          - `type: "web_search_20260209"`

                          - `name: "web_search"`

                            Name of the tool.

                            This is how the tool will be called by the model and in `tool_use` blocks.

                          - `allowed_callers: optional array of "direct" or "code_execution_20250825" or "code_execution_20260120" or "code_execution_20260521"`

                            - `"direct"`

                            - `"code_execution_20250825"`

                            - `"code_execution_20260120"`

                            - `"code_execution_20260521"`

                          - `allowed_domains: optional array of string or null`

                            If provided, only these domains will be included in results. Cannot be used alongside `blocked_domains`.

                          - `blocked_domains: optional array of string or null`

                            If provided, these domains will never appear in results. Cannot be used alongside `allowed_domains`.

                          - `cache_control: optional BetaCacheControlEphemeral or null`

                            Create a cache control breakpoint at this content block.

                          - `defer_loading: optional boolean`

                            If true, tool will not be included in initial system prompt. Only loaded when returned via tool_reference from tool search.

                          - `max_uses: optional number or null`

                            Maximum number of times the tool can be used in the API request.

                            minimum: 1

                          - `strict: optional boolean`

                            When true, guarantees schema validation on tool names and inputs

                          - `user_location: optional BetaUserLocation or null`

                            Parameters for the user's location. Used to provide more relevant search results.

                        - `BetaWebFetchTool20260209 object`

                          - `type: "web_fetch_20260209"`

                          - `name: "web_fetch"`

                            Name of the tool.

                            This is how the tool will be called by the model and in `tool_use` blocks.

                          - `allowed_callers: optional array of "direct" or "code_execution_20250825" or "code_execution_20260120" or "code_execution_20260521"`

                            - `"direct"`

                            - `"code_execution_20250825"`

                            - `"code_execution_20260120"`

                            - `"code_execution_20260521"`

                          - `allowed_domains: optional array of string or null`

                            List of domains to allow fetching from

                          - `blocked_domains: optional array of string or null`

                            List of domains to block fetching from

                          - `cache_control: optional BetaCacheControlEphemeral or null`

                            Create a cache control breakpoint at this content block.

                          - `citations: optional BetaCitationsConfigParam or null`

                            Citations configuration for fetched documents. Citations are disabled by default.

                          - `defer_loading: optional boolean`

                            If true, tool will not be included in initial system prompt. Only loaded when returned via tool_reference from tool search.

                          - `max_content_tokens: optional number or null`

                            Maximum number of tokens used by including web page text content in the context. The limit is approximate and does not apply to binary content such as PDFs.

                            minimum: 1

                          - `max_uses: optional number or null`

                            Maximum number of times the tool can be used in the API request.

                            minimum: 1

                          - `strict: optional boolean`

                            When true, guarantees schema validation on tool names and inputs

                          - `url_sources: optional BetaWebFetchURLSources or null`

                            Which sources contribute to the set of URLs the tool may fetch. Omitted means every source.

                        - `BetaWebFetchTool20260309 object`

                          Web fetch tool with use_cache parameter for bypassing cached content.

                          - `type: "web_fetch_20260309"`

                          - `name: "web_fetch"`

                            Name of the tool.

                            This is how the tool will be called by the model and in `tool_use` blocks.

                          - `allowed_callers: optional array of "direct" or "code_execution_20250825" or "code_execution_20260120" or "code_execution_20260521"`

                            - `"direct"`

                            - `"code_execution_20250825"`

                            - `"code_execution_20260120"`

                            - `"code_execution_20260521"`

                          - `allowed_domains: optional array of string or null`

                            List of domains to allow fetching from

                          - `blocked_domains: optional array of string or null`

                            List of domains to block fetching from

                          - `cache_control: optional BetaCacheControlEphemeral or null`

                            Create a cache control breakpoint at this content block.

                          - `citations: optional BetaCitationsConfigParam or null`

                            Citations configuration for fetched documents. Citations are disabled by default.

                          - `defer_loading: optional boolean`

                            If true, tool will not be included in initial system prompt. Only loaded when returned via tool_reference from tool search.

                          - `max_content_tokens: optional number or null`

                            Maximum number of tokens used by including web page text content in the context. The limit is approximate and does not apply to binary content such as PDFs.

                            minimum: 1

                          - `max_uses: optional number or null`

                            Maximum number of times the tool can be used in the API request.

                            minimum: 1

                          - `strict: optional boolean`

                            When true, guarantees schema validation on tool names and inputs

                          - `url_sources: optional BetaWebFetchURLSources or null`

                            Which sources contribute to the set of URLs the tool may fetch. Omitted means every source.

                          - `use_cache: optional boolean`

                            Whether to use cached content. Set to false to bypass the cache and fetch fresh content. Only set to false when the user explicitly requests fresh content or when fetching rapidly-changing sources.

                        - `BetaWebSearchTool20260318 object`

                          - `type: "web_search_20260318"`

                          - `name: "web_search"`

                            Name of the tool.

                            This is how the tool will be called by the model and in `tool_use` blocks.

                          - `allowed_callers: optional array of "direct" or "code_execution_20250825" or "code_execution_20260120" or "code_execution_20260521"`

                            - `"direct"`

                            - `"code_execution_20250825"`

                            - `"code_execution_20260120"`

                            - `"code_execution_20260521"`

                          - `allowed_domains: optional array of string or null`

                            If provided, only these domains will be included in results. Cannot be used alongside `blocked_domains`.

                          - `blocked_domains: optional array of string or null`

                            If provided, these domains will never appear in results. Cannot be used alongside `allowed_domains`.

                          - `cache_control: optional BetaCacheControlEphemeral or null`

                            Create a cache control breakpoint at this content block.

                          - `defer_loading: optional boolean`

                            If true, tool will not be included in initial system prompt. Only loaded when returned via tool_reference from tool search.

                          - `max_uses: optional number or null`

                            Maximum number of times the tool can be used in the API request.

                            minimum: 1

                          - `response_inclusion: optional "full" or "excluded"`

                            How this tool's result blocks appear in the API response when the result was consumed by a completed code_execution call in the same turn. 'full' returns the complete content (default). 'excluded' drops the nested server_tool_use and result block pair entirely. Results from direct calls, or from code_execution calls that paused before completing, are always returned in full so they can be sent back on the next turn.

                            - `"full"`

                            - `"excluded"`

                          - `strict: optional boolean`

                            When true, guarantees schema validation on tool names and inputs

                          - `user_location: optional BetaUserLocation or null`

                            Parameters for the user's location. Used to provide more relevant search results.

                        - `BetaWebFetchTool20260318 object`

                          - `type: "web_fetch_20260318"`

                          - `name: "web_fetch"`

                            Name of the tool.

                            This is how the tool will be called by the model and in `tool_use` blocks.

                          - `allowed_callers: optional array of "direct" or "code_execution_20250825" or "code_execution_20260120" or "code_execution_20260521"`

                            - `"direct"`

                            - `"code_execution_20250825"`

                            - `"code_execution_20260120"`

                            - `"code_execution_20260521"`

                          - `allowed_domains: optional array of string or null`

                            List of domains to allow fetching from

                          - `blocked_domains: optional array of string or null`

                            List of domains to block fetching from

                          - `cache_control: optional BetaCacheControlEphemeral or null`

                            Create a cache control breakpoint at this content block.

                          - `citations: optional BetaCitationsConfigParam or null`

                            Citations configuration for fetched documents. Citations are disabled by default.

                          - `defer_loading: optional boolean`

                            If true, tool will not be included in initial system prompt. Only loaded when returned via tool_reference from tool search.

                          - `max_content_tokens: optional number or null`

                            Maximum number of tokens used by including web page text content in the context. The limit is approximate and does not apply to binary content such as PDFs.

                            minimum: 1

                          - `max_uses: optional number or null`

                            Maximum number of times the tool can be used in the API request.

                            minimum: 1

                          - `response_inclusion: optional "full" or "excluded"`

                            How this tool's result blocks appear in the API response when the result was consumed by a completed code_execution call in the same turn. 'full' returns the complete content (default). 'excluded' drops the nested server_tool_use and result block pair entirely. Results from direct calls, or from code_execution calls that paused before completing, are always returned in full so they can be sent back on the next turn.

                            - `"full"`

                            - `"excluded"`

                          - `strict: optional boolean`

                            When true, guarantees schema validation on tool names and inputs

                          - `url_sources: optional BetaWebFetchURLSources or null`

                            Which sources contribute to the set of URLs the tool may fetch. Omitted means every source.

                          - `use_cache: optional boolean`

                            Whether to use cached content. Set to false to bypass the cache and fetch fresh content. Only set to false when the user explicitly requests fresh content or when fetching rapidly-changing sources.

                        - `BetaAdvisorTool20260301 object`

                          - `type: "advisor_20260301"`

                          - `model: Model`

                            The model that will complete your prompt.

                            See [models](https://docs.anthropic.com/en/docs/models-overview) for additional details and options.

                            - `"claude-opus-5-6"`

                              Powerful intelligence for coding, knowledge work, and long-running agents

                            - `"claude-sonnet-5-6"`

                              Efficient model for coding and agents

                            - `"claude-fable-5-2"`

                              Built for the most ambitious work in coding, enterprise workflows, and the sciences

                            - `"claude-mythos-5-2"`

                              Built for the most demanding cybersecurity and life sciences research, available through verification programs

                            - `"claude-haiku-5-5"`

                              Fastest model for high-volume, real-time tasks

                            - `"claude-sonnet-5-5"`

                              Efficient model for coding and agents

                            - `"claude-fable-5-1"`

                              Frontier intelligence for ambitious tasks across coding, scientific discovery, and enterprise workflows

                            - `"claude-opus-5-5"`

                              Powerful intelligence for coding, knowledge work, and long-running agents

                            - `"claude-mythos-5-1"`

                              Our most capable model for cybersecurity and biology research, available through trusted access programs

                            - `"claude-sonnet-5"`

                              Efficient model for coding and agents

                            - `"claude-fable-5"`

                              Next generation of intelligence for the hardest knowledge work and coding problems

                            - `"claude-mythos-5"`

                              Most capable model for cybersecurity and biology research

                            - `"claude-opus-5"`

                              Powerful intelligence for long-running agents and coding

                            - `"claude-opus-4-8"`

                              Powerful intelligence for long-running agents and coding

                            - `"claude-opus-4-7"`

                              Powerful intelligence for long-running agents and coding

                            - `"claude-opus-4-6"`

                              Powerful intelligence for long-running agents and coding

                            - `"claude-sonnet-4-6"`

                              Best combination of speed and intelligence

                            - `"claude-haiku-4-5"`

                            - `"claude-haiku-4-5-20251001"`

                            - `"claude-opus-4-5"`

                              **Deprecated**: Will reach end-of-life on January 22, 2027. Please migrate to claude-opus-5-5. Visit https://docs.anthropic.com/en/docs/resources/model-deprecations for more information.

                              Powerful intelligence for long-running agents and coding

                            - `"claude-opus-4-5-20251101"`

                              **Deprecated**: Will reach end-of-life on January 22, 2027. Please migrate to claude-opus-5-5. Visit https://docs.anthropic.com/en/docs/resources/model-deprecations for more information.

                              Powerful intelligence for long-running agents and coding

                            - `string`

                          - `name: "advisor"`

                            Name of the tool.

                            This is how the tool will be called by the model and in `tool_use` blocks.

                          - `allowed_callers: optional array of "direct" or "code_execution_20250825" or "code_execution_20260120" or "code_execution_20260521"`

                            - `"direct"`

                            - `"code_execution_20250825"`

                            - `"code_execution_20260120"`

                            - `"code_execution_20260521"`

                          - `cache_control: optional BetaCacheControlEphemeral or null`

                            Create a cache control breakpoint at this content block.

                          - `caching: optional BetaCacheControlEphemeral or null`

                            Caching for the advisor's own prompt. When set, each advisor call writes a cache entry at the given TTL so subsequent calls in the same conversation read the stable prefix. When omitted, the advisor prompt is not cached.

                          - `defer_loading: optional boolean`

                            If true, tool will not be included in initial system prompt. Only loaded when returned via tool_reference from tool search.

                          - `max_tokens: optional number or null`

                            Bounds the advisor's total output (thinking + text) per call. When the advisor hits this cap, the returned advisor_result or advisor_redacted_result block carries stop_reason='max_tokens', and a truncation note is appended to the advice text the worker model sees (inside the encrypted blob in redacted mode). When set, the API also passes the advisor its remaining-token budget, so the advisor shapes its output toward the cap. When omitted, the advisor model's default output cap applies and the API doesn't pass a budget.

                            minimum: 1024

                          - `max_uses: optional number or null`

                            Maximum number of times the tool can be used in the API request.

                            minimum: 1

                          - `strict: optional boolean`

                            When true, guarantees schema validation on tool names and inputs

                        - `BetaToolSearchToolBM25_20251119 object`

                          - `type: "tool_search_tool_bm25_20251119" or "tool_search_tool_bm25"`

                            - `"tool_search_tool_bm25_20251119"`

                            - `"tool_search_tool_bm25"`

                          - `name: "tool_search_tool_bm25"`

                            Name of the tool.

                            This is how the tool will be called by the model and in `tool_use` blocks.

                          - `allowed_callers: optional array of "direct" or "code_execution_20250825" or "code_execution_20260120" or "code_execution_20260521"`

                            - `"direct"`

                            - `"code_execution_20250825"`

                            - `"code_execution_20260120"`

                            - `"code_execution_20260521"`

                          - `cache_control: optional BetaCacheControlEphemeral or null`

                            Create a cache control breakpoint at this content block.

                          - `defer_loading: optional boolean`

                            If true, tool will not be included in initial system prompt. Only loaded when returned via tool_reference from tool search.

                          - `strict: optional boolean`

                            When true, guarantees schema validation on tool names and inputs

                        - `BetaToolSearchToolRegex20251119 object`

                          - `type: "tool_search_tool_regex_20251119" or "tool_search_tool_regex"`

                            - `"tool_search_tool_regex_20251119"`

                            - `"tool_search_tool_regex"`

                          - `name: "tool_search_tool_regex"`

                            Name of the tool.

                            This is how the tool will be called by the model and in `tool_use` blocks.

                          - `allowed_callers: optional array of "direct" or "code_execution_20250825" or "code_execution_20260120" or "code_execution_20260521"`

                            - `"direct"`

                            - `"code_execution_20250825"`

                            - `"code_execution_20260120"`

                            - `"code_execution_20260521"`

                          - `cache_control: optional BetaCacheControlEphemeral or null`

                            Create a cache control breakpoint at this content block.

                          - `defer_loading: optional boolean`

                            If true, tool will not be included in initial system prompt. Only loaded when returned via tool_reference from tool search.

                          - `strict: optional boolean`

                            When true, guarantees schema validation on tool names and inputs

                        - `BetaMCPToolset object`

                          Configuration for a group of tools from an MCP server.

                          Allows configuring enabled status and defer_loading for all tools
                          from an MCP server, with optional per-tool overrides.

                          - `type: "mcp_toolset"`

                          - `mcp_server_name: string`

                            Name of the MCP server to configure tools for

                            minLength: 1, maxLength: 255

                          - `cache_control: optional BetaCacheControlEphemeral or null`

                            Create a cache control breakpoint at this content block.

                          - `configs: optional map[BetaMCPToolConfig] or null`

                            Configuration overrides for specific tools, keyed by tool name

                            - `defer_loading: optional boolean`

                            - `enabled: optional boolean`

                          - `default_config: optional BetaMCPToolDefaultConfig`

                            Default configuration applied to all tools from this server

                            - `defer_loading: optional boolean`

                            - `enabled: optional boolean`

                          - `tools: optional array of BetaMCPToolParam or null`

                            The server's tool listing, pinned: when present, the server is not asked for its tools before sampling and exactly these entries, with `default_config` and `configs` applied, are the toolset's tools. Copy it from the `mcp_tool_listing` block of an earlier response.

                            - `input_schema: map[unknown]`

                              The tool's input schema as the MCP server lists it, verbatim.

                            - `name: string`

                              The tool's name as the MCP server lists it (not prefixed with the server name).

                              minLength: 1

                            - `description: optional string or null`

                              The tool's description as the MCP server lists it.

                        - `BetaWaitTool20261101 object`

                          The tool that the model calls when it has nothing to do until a running
                          tool call has a result.

                          Declare it from the first request of a conversation, so that `tools` does not
                          change midway. A request must declare it once `messages` holds a `tool_result`
                          whose `status` is `running`, or a later result for the same call.

                          The API does not wait. After a `wait` call, send your next request when a
                          result is ready, or when any `timeout_seconds` in the `wait` call's input or
                          your `max_wait_seconds` has passed. In that request, answer the `wait` call
                          with a `tool_result` of its own, and send each ready result as a `tool_result`
                          with the `tool_use_id` of the call that it belongs to.

                          - `type: "wait_20261101"`

                          - `name: "wait"`

                            Name of the tool.

                            This is how the tool will be called by the model and in `tool_use` blocks.

                          - `cache_control: optional BetaCacheControlEphemeral or null`

                            Create a cache control breakpoint at this content block.

                          - `max_wait_seconds: optional number`

                            The longest that one wait may last, in seconds. The model is told this limit. The API does not enforce it, so your code must end the wait.

                            minimum: 1, maximum: 86400

                - `BetaResponseToolRemovalBlock object`

                  An entry of a `compaction` block's `tool_changes`: a tool of the
                  request's `tools` (or an MCP tool or toolset) that the compacted range
                  withdrew. Send it back unchanged.

                  - `type: "tool_removal"`

                    default: tool_removal

                  - `tool: BetaResponseToolChangeToolReference or BetaResponseToolChangeMCPToolReference or BetaResponseToolChangeMCPToolsetReference`

                    A reference to the withdrawn `tools` entry, MCP tool or MCP toolset.

                    - `BetaResponseToolChangeToolReference object`

                      Reference to a single tool, by the name the model uses to call it, as
                      a `compaction` block's `tool_changes` entry reports it: a tool
                      declared in `tools` or defined by an earlier `tool_addition` block.
                      Send it back unchanged with the block.

                    - `BetaResponseToolChangeMCPToolReference object`

                      Reference to a single MCP tool, by its server and its name on that
                      server, as a `compaction` block's `tool_changes` entry reports it.
                      Send it back unchanged with the block.

                    - `BetaResponseToolChangeMCPToolsetReference object`

                      Reference to every tool in the named MCP server's toolset, as a
                      `compaction` block's `tool_changes` entry reports it. Send it back
                      unchanged with the block.

            - `BetaFallbackBlock object`

              Marks the point in `content` where one model's output gives way to the next.

              One block appears per hop where a preceding model actually ran this turn and
              declined. A turn where no preceding model ran and declined has no such
              boundary and carries no block — the signal for whether a fallback model
              served the response is the presence of a `fallback_message` entry in
              `usage.iterations`, not this block.

              The block is treated like a server-tool content block for streaming: it
              arrives via the standard `content_block_start` / `content_block_stop`
              pair and carries no deltas.

              - `type: "fallback"`

                default: fallback

              - `from: BetaFallbackInfo`

                The model whose output ends at this point — the model that declined at this hop. When the declining hop is the requested model, its `model` echoes the top-level `model` string the caller sent (alias or canonical); when the declining hop is a fallback model, its `model` is that model's canonical id.

                - `model: Model`

                  The model that will complete your prompt.

                  See [models](https://docs.anthropic.com/en/docs/models-overview) for additional details and options.

              - `to: BetaFallbackInfo`

                The fallback model producing the content that follows this block. Its `model` is always the canonical id.

              - `trigger: BetaFallbackRefusalTrigger`

                What caused the `from` model to hand over at this hop.

                - `type: "refusal"`

                  default: refusal

                - `category: "cyber" or "bio" or "frontier_llm" or 3 more or null`

                  The policy category that triggered the `from` model's refusal at this hop. `null` when the refusal doesn't map to a named category. Same vocabulary as `stop_details.category`.

                  - `"cyber"`

                    The request could enable cyber harm, such as malware or exploit development. Benign cybersecurity work can also trigger this category.

                  - `"bio"`

                    The request could enable biological harm, such as dangerous lab methods. Beneficial life sciences work can also trigger this category.

                  - `"frontier_llm"`

                    The request may involve work that could speed up frontier AI development. Adjacent AI research work can also trigger this category.

                  - `"reasoning_extraction"`

                    The request asks the model to reproduce its internal reasoning in the response text. To get reasoning in a structured form instead, use [adaptive thinking](https://platform.claude.com/docs/en/build-with-claude/adaptive-thinking?sdk=http).

                  - `"general_harms"`

                    The request could be related to an area that was determined as harmful. Benign work might sometimes trigger this category.

                  - `"cryptanalysis"`

                    The request could help with research aimed at breaking widely used cryptography deployed in real-world systems, including legacy or deprecated schemes, or at solving the math problems that this cryptography relies on. Benign math and cybersecurity work can also trigger this category.

            - `BetaMCPToolListingBlock object`

              The tool listing the server fetched from an MCP server while producing
              this response. Send the assistant message back unchanged, this block
              included, so later requests use this listing instead of asking the MCP
              server again.

              - `type: "mcp_tool_listing"`

                default: mcp_tool_listing

              - `mcp_server_name: string`

              - `tools: array of BetaMCPTool`

                - `input_schema: map[unknown]`

                - `name: string`

                - `description: optional string`

          - `context_management: BetaContextManagementResponse or null`

            Context management response.

            Information about context management strategies applied during the request.

            - `applied_edits: array of BetaClearToolUses20250919EditResponse or BetaClearThinking20251015EditResponse`

              List of context management edits that were applied.

              - `BetaClearToolUses20250919EditResponse object`

                - `type: "clear_tool_uses_20250919"`

                  The type of context management edit applied.

                  default: clear_tool_uses_20250919

                - `cleared_input_tokens: number`

                  Number of input tokens cleared by this edit.

                  minimum: 0

                - `cleared_tool_uses: number`

                  Number of tool uses that were cleared.

                  minimum: 0

              - `BetaClearThinking20251015EditResponse object`

                - `type: "clear_thinking_20251015"`

                  The type of context management edit applied.

                  default: clear_thinking_20251015

                - `cleared_input_tokens: number`

                  Number of input tokens cleared by this edit.

                  minimum: 0

                - `cleared_thinking_turns: number`

                  Number of thinking turns that were cleared.

                  minimum: 0

          - `diagnostics: BetaDiagnostics or null`

            Request-level diagnostics. `null` when the request did not supply `diagnostics`, or when it did and no prompt-cache divergence was detected.

            - `cache_miss_reason: BetaCacheMissReason or null`

              Explains why the prompt cache could not fully reuse the prefix from the request identified by `diagnostics.previous_message_id`. `null` means diagnosis is still pending — the response was serialized before the background comparison completed.

              - `BetaCacheMissModelChanged object`

                A `cache_miss_reason` for a request whose `model` or `speed` differs from the previous request's.

                See the [cache diagnostics guide](https://platform.claude.com/docs/en/build-with-claude/cache-diagnostics?sdk=http#cache-miss-reason-types) to learn what to change for each reason.

                - `type: "model_changed"`

                  default: model_changed

                - `cache_missed_input_tokens: number`

                  Approximate number of input tokens that would have been read from cache had the prefix matched the previous request.

              - `BetaCacheMissSystemChanged object`

                A `cache_miss_reason` for a request whose `system` differs from the previous request's.

                See the [cache diagnostics guide](https://platform.claude.com/docs/en/build-with-claude/cache-diagnostics?sdk=http#cache-miss-reason-types) to learn what to change for each reason.

                - `type: "system_changed"`

                  default: system_changed

                - `cache_missed_input_tokens: number`

                  Approximate number of input tokens that would have been read from cache had the prefix matched the previous request.

              - `BetaCacheMissToolsChanged object`

                A `cache_miss_reason` for a request whose `tools` differ from the previous request's, for example because tools were added, removed, or reordered.

                See the [cache diagnostics guide](https://platform.claude.com/docs/en/build-with-claude/cache-diagnostics?sdk=http#cache-miss-reason-types) to learn what to change for each reason.

                - `type: "tools_changed"`

                  default: tools_changed

                - `cache_missed_input_tokens: number`

                  Approximate number of input tokens that would have been read from cache had the prefix matched the previous request.

              - `BetaCacheMissMessagesChanged object`

                A `cache_miss_reason` for a request whose `messages` differ from the previous request's in an earlier entry, instead of only having entries appended. The `model`, `system`, and `tools` match.

                See the [cache diagnostics guide](https://platform.claude.com/docs/en/build-with-claude/cache-diagnostics?sdk=http#cache-miss-reason-types) to learn what to change for each reason.

                - `type: "messages_changed"`

                  default: messages_changed

                - `cache_missed_input_tokens: number`

                  Approximate number of input tokens that would have been read from cache had the prefix matched the previous request.

              - `BetaCacheMissPreviousMessageNotFound object`

                A `cache_miss_reason` for when the API doesn't have a stored record of the request that `diagnostics.previous_message_id` references.

                This doesn't mean that this request changed.

                See the [cache diagnostics guide](https://platform.claude.com/docs/en/build-with-claude/cache-diagnostics?sdk=http#cache-miss-reason-types) to learn what to change for each reason.

                - `type: "previous_message_not_found"`

                  default: previous_message_not_found

              - `BetaCacheMissUnavailable object`

                A `cache_miss_reason` for when the API can't give a diagnosis. The request itself was processed normally.

                This includes a request whose `model`, `system`, and `tools` match the previous request's but whose other prompt-affecting parameters, such as `thinking` or `tool_choice`, differ.

                See the [cache diagnostics guide](https://platform.claude.com/docs/en/build-with-claude/cache-diagnostics?sdk=http#cache-miss-reason-types) to learn what to change for each reason.

                - `type: "unavailable"`

                  default: unavailable

          - `model: Model`

            The model that will complete your prompt.

            See [models](https://docs.anthropic.com/en/docs/models-overview) for additional details and options.

          - `role: "assistant"`

            Conversational role of the generated message.

            This will always be `"assistant"`.

            default: assistant

          - `stop_details: BetaStopDetails or null`

            Structured information about why model output stopped.

            This is `null` when the `stop_reason` has no additional detail to report.

            - `BetaRefusalStopDetails object`

              Structured information about a refusal.

              - `type: "refusal"`

                default: refusal

              - `category: "cyber" or "bio" or "frontier_llm" or 3 more or null`

                The policy category that triggered the refusal.

                `null` when the refusal doesn't map to a named category.

                - `"cyber"`

                  The request could enable cyber harm, such as malware or exploit development. Benign cybersecurity work can also trigger this category.

                - `"bio"`

                  The request could enable biological harm, such as dangerous lab methods. Beneficial life sciences work can also trigger this category.

                - `"frontier_llm"`

                  The request may involve work that could speed up frontier AI development. Adjacent AI research work can also trigger this category.

                - `"reasoning_extraction"`

                  The request asks the model to reproduce its internal reasoning in the response text. To get reasoning in a structured form instead, use [adaptive thinking](https://platform.claude.com/docs/en/build-with-claude/adaptive-thinking?sdk=http).

                - `"general_harms"`

                  The request could be related to an area that was determined as harmful. Benign work might sometimes trigger this category.

                - `"cryptanalysis"`

                  The request could help with research aimed at breaking widely used cryptography deployed in real-world systems, including legacy or deprecated schemes, or at solving the math problems that this cryptography relies on. Benign math and cybersecurity work can also trigger this category.

              - `explanation: string or null`

                Human-readable explanation of the refusal.

                This text is not guaranteed to be stable. `null` when no explanation is available for the category.

              - `fallback_credit_token: string or null`

                Opaque code that refunds the cache-miss cost when retrying this refused
                request on the fallback model. Pass it as `fallback_credit_token` on the
                retry request. Expires 5 minutes after the refusal.

                The retry is sent either with the same request body (`system`, `messages`,
                `tools`, and other render-shaping fields), or with the same body plus one
                appended `assistant` message whose content is the partial text (with any
                trailing whitespace stripped from the final text block) and paired
                server-tool blocks from this refusal — which also authorizes that
                appended turn as an assistant-prefill continuation on models that otherwise
                disallow prefill. A token minted mid-server-tool-loop whose partial content
                was continuable may only be redeemed the second way — if a same-body retry
                is rejected with a 400 saying the token must be redeemed by continuing the
                partial response, retry the second way instead. Either way: same workspace,
                same platform; a mismatch is a 400. Resending a token for an already-warm
                prefix is permitted but yields no additional credit.

                `null` when the refused model isn't eligible for a fallback credit.

              - `fallback_has_prefill_claim: boolean or null`

                Whether the accompanying `fallback_credit_token` may be redeemed with the
                appended-assistant retry form. Only set when `fallback_credit_token` is
                present.

                `true`: retry by resending the same request body plus one appended
                `assistant` message whose content is this response's `content` with any
                trailing whitespace stripped from the final text block and unpaired
                `tool_use` blocks omitted (the same appended-turn shape described on
                `fallback_credit_token`), with the token attached. `false`: retry by
                resending the original request body unchanged, with the token attached —
                the appended-assistant form is not available for this refusal (no
                continuable partial content, or the request uses `output_format` or a
                `tool_choice` that forces tool use). One exception: when the request used
                `output_format` or a forced `tool_choice` and the refusal arrived after
                server tools (including MCP connector tools) had already executed, the
                token may not be redeemable by either retry form; if the exact-body retry
                is then rejected with a 400 saying the token must be redeemed by
                continuing the partial response, discard the token and retry without it.

                Advisory: if an appended-assistant retry is rejected with a 400 despite
                `true`, fall back to resending the original request body with the token.

              - `recommended_model: string or null`

                The server's suggested retry target for this refusal. Populated when a fallback attempt could not be made (the fallback model's rate limit was exhausted, or it was overloaded); names the fallback model the caller can retry directly. Null otherwise.

              - `resumption: BetaRefusalStopDetailsResumption or null`

                Whether another model can take over the turn with a token. `null` when the request does not enable `resumption`. When it is set, `fallback_credit_token` and `fallback_has_prefill_claim` are `null`.

                - `BetaResumptionAvailableOnOtherModel object`

                  This refusal has a token for another model.

                  - `type: "available_on_other_model"`

                    default: available_on_other_model

                  - `token: string`

                    Opaque token that lets another model take over the turn. Send the request again with `model` set to a permitted fallback target of the model that refused, without `fallbacks`, and with `resumption` set to `{"type": "enabled", "token": "..."}`, using this value as the token. To continue the turn, end `messages` in all of the complete blocks of the turn. To start again, send none of them. The token expires 5 minutes after the refusal.

                - `BetaResumptionUnavailable object`

                  This stop has no token.

                  - `type: "unavailable"`

                    default: unavailable

            - `BetaPauseStopDetails object`

              The server paused the turn. The caller continues it by sending the request again with the response's content at the end of `messages` in an `assistant` message. That request also sends the token, or disables `resumption`.

              - `type: "pause_turn"`

                default: pause_turn

              - `resumption: BetaStopDetailsResumption`

                Whether this stop has a token.

                - `BetaResumptionAvailable object`

                  This stop has a token.

                  - `type: "available"`

                    default: available

                  - `token: string`

                    Opaque token that continues the turn. Send the request again with the response's content at the end of `messages` in an `assistant` message, and `resumption` set to `{"type": "enabled", "token": "..."}`, using this value as the token.

                    Store the token and send it back unchanged, within 24 hours. It can be far larger than the rest of the response, and its size and encoding can change.

                - `BetaResumptionUnavailable object`

                  This stop has no token.

            - `BetaMaxTokensStopDetails object`

              The response reached `max_tokens`.

              - `type: "max_tokens"`

                default: max_tokens

              - `resumption: BetaStopDetailsResumption`

                Whether this stop has a token.

            - `BetaServerTimeoutStopDetails object`

              The response reached the server timeout.

              - `type: "server_timeout"`

                default: server_timeout

              - `resumption: BetaStopDetailsResumption`

                Whether this stop has a token.

            - `BetaEndTurnStopDetails object`

              The model reached a natural stopping point.

              - `type: "end_turn"`

                default: end_turn

            - `BetaToolUseStopDetails object`

              The model called one or more tools.

              - `type: "tool_use"`

                default: tool_use

            - `BetaStopSequenceStopDetails object`

              The model wrote a stop sequence.

              - `type: "stop_sequence"`

                default: stop_sequence

            - `BetaCompactionStopDetails object`

              The server compacted the conversation.

              - `type: "compaction"`

                default: compaction

            - `BetaModelContextWindowExceededStopDetails object`

              The turn filled the model's context window.

              - `type: "model_context_window_exceeded"`

                default: model_context_window_exceeded

            - `BetaSchemaEnforcementFailedStopDetails object`

              The model's output didn't match your schema.

              - `type: "schema_enforcement_failed"`

                default: schema_enforcement_failed

          - `stop_reason: BetaStopReason or null`

            The reason the response stopped.

            Possible values:

            * `"end_turn"`: The model reached a natural stopping point.
            * `"max_tokens"`: The response reached your `max_tokens` limit or the model's maximum.
            * `"stop_sequence"`: The model generated one of your `stop_sequences`.
            * `"tool_use"`: The model called one or more tools.
            * `"pause_turn"`: The API paused a long-running turn. To continue, send the response back as-is in another request.
            * `"refusal"`: Streaming classifiers intervened to handle a possible policy violation.
            * `"model_context_window_exceeded"`: The model reached its context window limit.
            * `"schema_enforcement_failed"`: The model's output didn't match the schema of your output format or strict tool. Discard the response, and don't run its tool calls.

            This value is null only in the `message_start` event of a streaming response.

            - `"end_turn"`

            - `"max_tokens"`

            - `"stop_sequence"`

            - `"tool_use"`

            - `"pause_turn"`

            - `"server_timeout"`

            - `"compaction"`

            - `"refusal"`

            - `"model_context_window_exceeded"`

            - `"schema_enforcement_failed"`

          - `stop_sequence: string or null`

            Which custom stop sequence was generated, if any.

            This value will be a non-null string if one of your custom stop sequences was generated.

          - `usage: BetaUsage`

            Billing and rate-limit usage.

            Anthropic's API bills and rate-limits by token counts, as tokens represent the underlying cost to our systems.

            Under the hood, the API transforms requests into a format suitable for the model. The model's output then goes through a parsing stage before becoming an API response. As a result, the token counts in `usage` will not match one-to-one with the exact visible content of an API request or response.

            For example, `output_tokens` will be non-zero, even for an empty string response from Claude.

            Total input tokens in a request is the summation of `input_tokens`, `cache_creation_input_tokens`, and `cache_read_input_tokens`.

            - `cache_creation: BetaCacheCreation or null`

              Breakdown of cached tokens by TTL

              - `ephemeral_1h_input_tokens: number`

                The number of input tokens used to create the 1 hour cache entry.

                default: 0, minimum: 0

              - `ephemeral_5m_input_tokens: number`

                The number of input tokens used to create the 5 minute cache entry.

                default: 0, minimum: 0

            - `cache_creation_input_tokens: number or null`

              The number of input tokens used to create the cache entry.

              minimum: 0

            - `cache_read_input_tokens: number or null`

              The number of input tokens read from the cache.

              minimum: 0

            - `fallback_credit: BetaFallbackCreditUsage or null`

              Outcome of the `fallback_credit_token` presented on this request.

              Present on every response to a non-batch request that carried a
              `fallback_credit_token`, in either redemption mode; absent otherwise (batch
              items accept and ignore the token and carry no outcome object).

              - `status: BetaFallbackCreditRedeemed or BetaFallbackCreditNotApplied`

                Whether the fallback-credit reprice was applied to this response's billing.

                A union discriminated on `type`. `redeemed`: the retry is billed as if
                the conversation had been on the retry model all along — including when the
                resulting shift is zero because there was nothing to move. `not_applied`:
                no reprice was applied; the arm's `reason` says why.

                - `BetaFallbackCreditRedeemed object`

                  The reprice was applied: the retry is billed as if the conversation
                  had been on the retry model all along.

                  - `type: "redeemed"`

                    default: redeemed

                - `BetaFallbackCreditNotApplied object`

                  No reprice was applied; `reason` says why.

                  - `type: "not_applied"`

                    default: not_applied

                  - `reason: "body_mismatch" or "continuation_excluded" or "continuation_only" or 9 more`

                    Why the reprice was not applied.

                    A closed enum; additions to the redemption-check vocabulary arrive as
                    deliberate schema updates.

                    - `"body_mismatch"`

                    - `"continuation_excluded"`

                    - `"continuation_only"`

                    - `"expired"`

                    - `"invalid_target_model"`

                    - `"not_enabled"`

                    - `"reprice_unavailable"`

                    - `"temporarily_unavailable"`

                    - `"variant_fields_present"`

                    - `"wrong_organization"`

                    - `"wrong_platform"`

                    - `"wrong_workspace"`

                  - `remove_to_redeem: optional array of string or null`

                    Request fields to remove before retrying, so the retry can redeem this
                    token.

                    Present exactly when `reason` is `variant_fields_present` — never null,
                    never an empty array; absent otherwise. Fields are named only from your own request, and only after
                    the sealed variant hash matched. A served best-effort retry has already
                    been billed at normal price; nothing redeems retroactively, but a corrected
                    re-send inside the token's five-minute window can still redeem.

            - `inference_geo: string or null`

              The geographic region where inference was performed for this request.

            - `input_tokens: number`

              The number of input tokens which were used.

              minimum: 0

            - `iterations: BetaIterationsUsage or null`

              Per-iteration token usage breakdown.

              Each entry represents one sampling iteration, with its own input/output token counts and cache statistics, discriminated by `type`. For `message` entries (model sampling iterations, such as the turns of a server-side tool use loop), this allows you to:

              - Calculate the context window size from the last `message` entry
              - Understand token accumulation across server-side tool use loops

              A `compaction` entry reports the token usage of the compaction operation itself — the server-side request that summarizes the context being closed — NOT the size of the context that was compacted away, and its token counts can be much smaller than that closed context (for example, a compaction that closes a ~200k-token context can report only a few thousand tokens). Do not derive the context window size from a `compaction` entry, even when it is the last entry. A `compaction` entry's tokens are not included in the top-level `usage` fields. When an input-token trigger is in effect (the default — 150,000 tokens unless configured otherwise), each `compaction` entry closes a context that had reached at least that threshold, though the context can exceed it by the final iteration's output and tool results.

              - `BetaMessageIterationUsage object`

                Token usage for a sampling iteration.

                - `type: "message"`

                  Usage for a sampling iteration

                  default: message

                - `cache_creation: BetaCacheCreation or null`

                  Breakdown of cached tokens by TTL

                - `cache_creation_input_tokens: number`

                  The number of input tokens used to create the cache entry.

                  default: 0, minimum: 0

                - `cache_read_input_tokens: number`

                  The number of input tokens read from the cache.

                  default: 0, minimum: 0

                - `input_tokens: number`

                  The number of input tokens which were used.

                  minimum: 0

                - `model: Model or null`

                  The model that will complete your prompt.

                  See [models](https://docs.anthropic.com/en/docs/models-overview) for additional details and options.

                - `output_tokens: number`

                  The number of output tokens which were used.

                  minimum: 0

              - `BetaCompactionIterationUsage object`

                Token usage for a compaction iteration.

                - `type: "compaction"`

                  Usage for a compaction iteration

                  default: compaction

                - `cache_creation: BetaCacheCreation or null`

                  Breakdown of cached tokens by TTL

                - `cache_creation_input_tokens: number`

                  The number of input tokens used to create the cache entry.

                  default: 0, minimum: 0

                - `cache_read_input_tokens: number`

                  The number of input tokens read from the cache.

                  default: 0, minimum: 0

                - `input_tokens: number`

                  The number of input tokens which were used.

                  minimum: 0

                - `output_tokens: number`

                  The number of output tokens which were used.

                  minimum: 0

              - `BetaAdvisorMessageIterationUsage object`

                Token usage for an advisor sub-inference iteration.

                - `type: "advisor_message"`

                  Usage for an advisor sub-inference iteration

                  default: advisor_message

                - `cache_creation: BetaCacheCreation or null`

                  Breakdown of cached tokens by TTL

                - `cache_creation_input_tokens: number`

                  The number of input tokens used to create the cache entry.

                  default: 0, minimum: 0

                - `cache_read_input_tokens: number`

                  The number of input tokens read from the cache.

                  default: 0, minimum: 0

                - `input_tokens: number`

                  The number of input tokens which were used.

                  minimum: 0

                - `model: Model`

                  The model that will complete your prompt.

                  See [models](https://docs.anthropic.com/en/docs/models-overview) for additional details and options.

                - `output_tokens: number`

                  The number of output tokens which were used.

                  minimum: 0

              - `BetaFallbackMessageIterationUsage object`

                Token usage for the fallback-model attempt of a server-side fallback request.

                The terminal entry of a fallback-served turn: when a fallback hop's
                output is the returned message, the entry for the iteration that
                completed it carries this type in place of `message`. A declined hop
                and the serving hop's earlier tool-loop iterations produce `message`
                entries. Whether a fallback model served the response is signalled by
                the presence of this entry in `usage.iterations`.

                - `type: "fallback_message"`

                  Usage for the fallback-model attempt that served the response

                  default: fallback_message

                - `cache_creation: BetaCacheCreation or null`

                  Breakdown of cached tokens by TTL

                - `cache_creation_input_tokens: number`

                  The number of input tokens used to create the cache entry.

                  default: 0, minimum: 0

                - `cache_read_input_tokens: number`

                  The number of input tokens read from the cache.

                  default: 0, minimum: 0

                - `input_tokens: number`

                  The number of input tokens which were used.

                  minimum: 0

                - `model: Model`

                  The model that will complete your prompt.

                  See [models](https://docs.anthropic.com/en/docs/models-overview) for additional details and options.

                - `output_tokens: number`

                  The number of output tokens which were used.

                  minimum: 0

            - `output_tokens: number`

              The number of output tokens which were used.

              minimum: 0

            - `output_tokens_details: BetaOutputTokensDetails or null`

              Breakdown of output tokens by category.

              `output_tokens` remains the inclusive, authoritative total used for billing.
              This object provides a read-only decomposition for observability — for example,
              how many of the billed output tokens were spent on internal reasoning that may
              have been summarized before being returned to you.

              - `thinking_tokens: number`

                Number of output tokens the model generated as internal reasoning, including
                the thinking-block delimiter tokens.

                Reflects the raw reasoning the model produced, not the (possibly shorter)
                summarized thinking text returned in the response body. It may differ from the model's exact
                generation count by a small number of tokens. Always ≤ `output_tokens`;
                `output_tokens - thinking_tokens` approximates the non-reasoning output.

                default: 0, minimum: 0

            - `server_tool_use: BetaServerToolUsage or null`

              The number of server tool requests.

              - `web_fetch_requests: number`

                The number of web fetch tool requests.

                default: 0, minimum: 0

              - `web_search_requests: number`

                The number of web search tool requests.

                default: 0, minimum: 0

            - `service_tier: "standard" or "priority" or "batch" or null`

              If the request used the priority, standard, or batch tier.

              - `"standard"`

              - `"priority"`

              - `"batch"`

            - `speed: "standard" or "fast" or null`

              The inference speed mode used for this request.

              - `"standard"`

              - `"fast"`

          - `incomplete_content: optional array of BetaIncompleteContentBlock`

            The block that was left out of `content` because the response stopped before the block finished. `[]` when no block was left out or the block is not shown, and in `message_start`: a streaming client builds the list from the block that closes with `incomplete: true`. Do not send an item back in a request.

            - `BetaIncompleteTextBlock object`

              - `type: "incomplete_text"`

                default: incomplete_text

              - `citations: array of BetaTextCitation or null`

                - `BetaCitationCharLocation object`

                - `BetaCitationPageLocation object`

                - `BetaCitationContentBlockLocation object`

                - `BetaCitationsWebSearchResultLocation object`

                - `BetaCitationSearchResultLocation object`

              - `text: string`

            - `BetaIncompleteThinkingBlock object`

              - `type: "incomplete_thinking"`

                default: incomplete_thinking

              - `thinking: string`

            - `BetaIncompleteToolUseBlock object`

              - `type: "incomplete_tool_use"`

                default: incomplete_tool_use

              - `name: string`

              - `partial_json: string`

                The input so far. It can be empty, and it can be invalid JSON.

              - `tool_use_id: string`

              - `toolset_name: string or null`

              - `caller: optional BetaToolUseCaller`

                Which party invoked the tool call: the model directly, or a server tool on its behalf.

                - `BetaDirectCaller object`

                  Tool invocation directly from the model.

                - `BetaServerToolCaller object`

                  Tool invocation generated by a server-side tool.

                - `BetaServerToolCaller20260120 object`

            - `BetaIncompleteServerToolUseBlock object`

              - `type: "incomplete_server_tool_use"`

                default: incomplete_server_tool_use

              - `name: string`

              - `partial_json: string`

                The input so far. It can be empty, and it can be invalid JSON.

              - `tool_use_id: string`

              - `caller: optional BetaToolUseCaller`

                Which party invoked the tool call: the model directly, or a server tool on its behalf.

            - `BetaIncompleteMCPToolUseBlock object`

              - `type: "incomplete_mcp_tool_use"`

                default: incomplete_mcp_tool_use

              - `name: string`

              - `partial_json: string`

                The input so far. It can be empty, and it can be invalid JSON.

              - `server_name: string`

              - `tool_use_id: string`

          - `input_transformations: optional array of BetaInputTransformation or null`

            Changes the API made to the request's input before showing it to the model,
            and blocks that failed a binding check but were left unchanged: one entry per
            block, in request order. Two entry types today. `thinking_dropped` — a
            `thinking`, `redacted_thinking` or `connector_text` block from the request's
            `messages` that was removed from the prompt instead of being shown to the
            model because it failed a binding check. `thinking_mismatch_allowed` — a
            `thinking` or `redacted_thinking` block that failed the conversation check
            (the conversation before it differs from the one it was created in, or it
            carries no record of one on a model that requires it) and was shown to the
            model all the same, because that check is not enforced for this request.
            More entry types may be added over time; ignore types you do not recognize.

            Requires `anthropic-beta: thinking-binding-controls-2026-08-01`. With this
            header, models that support extended thinking always return this array, even
            if it's empty (`[]`). Without the header, the API can still remove blocks but
            won't report them. Removed blocks don't count toward `usage.input_tokens`;
            blocks left in place do. When streaming, the array arrives in `message_start`.
            If a `message_delta` event sends the array again, use the last copy. After a
            mid-stream server-side model fallback, that copy lists the entries for the
            model that served the response.

            - `BetaThinkingDroppedInputTransformation object`

              - `type: "thinking_dropped"`

                Always `thinking_dropped` for this entry type.

                default: thinking_dropped

              - `path: string`

                Where the removed block was in your request, as `messages.{i}.content.{j}`:
                `i` indexes the `messages` array you sent and `j` that message's `content`
                array — the same form error messages use.

              - `reason: "model_binding_mismatch" or "prefix_binding_mismatch" or "organization_binding_mismatch" or "end_user_binding_mismatch"`

                Which binding check removed the block: `model_binding_mismatch` — it was
                created by a model whose reasoning the requested model may not read;
                `prefix_binding_mismatch` — the conversation before it differs from the
                conversation it was created in (the rest of that turn's consecutive thinking
                blocks are removed with it, each with this reason);
                `organization_binding_mismatch` — it was created under a different
                organization (an Anthropic organization, AWS account or Google Cloud project)
                and this organization is not one of its additional organizations;
                `end_user_binding_mismatch` — it was created for a different end user, or
                was removed by the consumer-organization binding. A block that would fail
                several checks reports one reason, in this order of precedence:
                `organization_binding_mismatch`, `end_user_binding_mismatch`,
                `model_binding_mismatch`, `prefix_binding_mismatch`.

                - `"model_binding_mismatch"`

                - `"prefix_binding_mismatch"`

                - `"organization_binding_mismatch"`

                - `"end_user_binding_mismatch"`

            - `BetaThinkingMismatchAllowedInputTransformation object`

              - `type: "thinking_mismatch_allowed"`

                Always `thinking_mismatch_allowed` for this entry type.

                default: thinking_mismatch_allowed

              - `path: string`

                Where the block is in your request, as `messages.{i}.content.{j}`:
                `i` indexes the `messages` array you sent and `j` that message's `content`
                array — the same form error messages use.

              - `reason: "model_binding_mismatch" or "prefix_binding_mismatch" or "organization_binding_mismatch" or "end_user_binding_mismatch"`

                Which binding check the block failed; the block was shown to the model all
                the same. Always `prefix_binding_mismatch` today — the conversation before
                the block differs from the conversation it was created in, or the block
                carries no record of one on a model that requires it. Were the check
                enforced for this request, the block would have been removed or the request
                rejected (`thinking.block_binding.prefix_mismatch_behavior`). A removal also
                takes the rest of that turn's consecutive thinking blocks, whereas here each
                block is checked on its own, so `thinking_mismatch_allowed` entries are a
                lower bound on what enforcement would remove.

                - `"model_binding_mismatch"`

                - `"prefix_binding_mismatch"`

                - `"organization_binding_mismatch"`

                - `"end_user_binding_mismatch"`

    - `content_unavailable_reason: BetaComplianceReviewContentUnavailableReason or null`

      Why `content` is null. Null when `content` is set. New types can appear, so accept a type that you don't know.

      - `BetaComplianceReviewContentNotCaptured object`

        No copy of the message was stored.

        - `type: "not_captured"`

      - `BetaComplianceReviewStoredCopyUnavailable object`

        A copy of the message was stored and can't be returned.

        - `type: "stored_copy_unavailable"`

    - `message_id: string`

      The ID of the message, such as `msg_...`.

    - `model: string or null`

      The model that the call named. Null when none was recorded.

### Beta Compliance Review Message Content

- `BetaComplianceReviewMessageContent = BetaComplianceReviewCreateMessageContent`

  The stored copy of one call.

  - `BetaComplianceReviewCreateMessageContent object`

    A request to create a message, and its response.

    - `type: "create_message"`

    - `request: map[unknown]`

      The `POST /v1/messages` request body, without thinking blocks or unpublished fields. For a user's message from an Anthropic app, such as Claude Code, `system` is a placeholder.

    - `response: BetaMessage or null`

      The model's `Message`, without thinking blocks or unpublished fields. Null when no response was stored, for example because the client disconnected.

      - `type: "message"`

        Object type.

        For Messages, this is always `"message"`.

        default: message

      - `id: string`

        Unique object identifier.

        The format and length of IDs may change over time.

      - `container: BetaContainer or null`

        Information about the container used in this request.

        This will be non-null if a container tool (e.g. code execution) was used.

        - `id: string`

          Identifier for the container used in this request

        - `expires_at: string`

          The time at which the container will expire.

          format: date-time

        - `skills: array of BetaContainerSkill or null`

          Skills loaded in the container

          - `type: "anthropic" or "custom"`

            Type of skill - either 'anthropic' (built-in) or 'custom' (user-defined)

            - `"anthropic"`

            - `"custom"`

          - `skill_id: string`

            Skill ID

            minLength: 1, maxLength: 64

          - `version: string`

            The resolved version: a skill version ID for custom skills.

            minLength: 1, maxLength: 64

      - `content: array of BetaContentBlock`

        Content generated by the model.

        This is an array of content blocks, each of which has a `type` that determines its shape.

        Example:

        ```json
        [{"type": "text", "text": "Hi, I'm Claude."}]
        ```

        If the request input `messages` ended with an `assistant` turn, then the response `content` will continue directly from that last turn. You can use this to constrain the model's output.

        For example, if the input `messages` were:

        ```json
        [
          {"role": "user", "content": "What's the Greek name for Sun? (A) Sol (B) Helios (C) Sun"},
          {"role": "assistant", "content": "The best answer is ("}
        ]
        ```

        Then the response `content` might be:

        ```json
        [{"type": "text", "text": "B)"}]
        ```

        - `BetaTextBlock object`

          - `type: "text"`

            default: text

          - `citations: array of BetaTextCitation or null`

            Citations supporting the text block.

            The type of citation returned will depend on the type of document being cited. Citing a PDF results in `page_location`, plain text results in `char_location`, and content document results in `content_block_location`.

            - `BetaCitationCharLocation object`

              - `type: "char_location"`

                default: char_location

              - `cited_text: string`

              - `document_index: number`

                minimum: 0

              - `document_title: string or null`

              - `end_char_index: number`

              - `file_id: string or null`

              - `start_char_index: number`

                minimum: 0

            - `BetaCitationPageLocation object`

              - `type: "page_location"`

                default: page_location

              - `cited_text: string`

              - `document_index: number`

                minimum: 0

              - `document_title: string or null`

              - `end_page_number: number`

              - `file_id: string or null`

              - `start_page_number: number`

                minimum: 1

            - `BetaCitationContentBlockLocation object`

              - `type: "content_block_location"`

                default: content_block_location

              - `cited_text: string`

                The full text of the cited block range, concatenated.

                Always equals the contents of `content[start_block_index:end_block_index]` joined together. The text block is the minimal citable unit; this field is never a substring of a single block. Not counted toward output tokens, and not counted toward input tokens when sent back in subsequent turns.

              - `document_index: number`

                minimum: 0

              - `document_title: string or null`

              - `end_block_index: number`

                Exclusive 0-based end index of the cited block range in the source's `content` array.

                Always greater than `start_block_index`; a single-block citation has `end_block_index = start_block_index + 1`.

              - `file_id: string or null`

              - `start_block_index: number`

                0-based index of the first cited block in the source's `content` array.

                minimum: 0

            - `BetaCitationsWebSearchResultLocation object`

              - `type: "web_search_result_location"`

                default: web_search_result_location

              - `cited_text: string`

              - `encrypted_index: string`

              - `title: string or null`

                maxLength: 512

              - `url: string`

            - `BetaCitationSearchResultLocation object`

              - `type: "search_result_location"`

                default: search_result_location

              - `cited_text: string`

                The full text of the cited block range, concatenated.

                Always equals the contents of `content[start_block_index:end_block_index]` joined together. The text block is the minimal citable unit; this field is never a substring of a single block. Not counted toward output tokens, and not counted toward input tokens when sent back in subsequent turns.

              - `end_block_index: number`

                Exclusive 0-based end index of the cited block range in the source's `content` array.

                Always greater than `start_block_index`; a single-block citation has `end_block_index = start_block_index + 1`.

              - `search_result_index: number`

                0-based index of the cited search result among all `search_result` content blocks in the request, in the order they appear across messages and tool results.

                Counted separately from `document_index`; server-side web search results are not included in this count.

                minimum: 0

              - `source: string`

              - `start_block_index: number`

                0-based index of the first cited block in the source's `content` array.

                minimum: 0

              - `title: string or null`

          - `text: string`

        - `BetaThinkingBlock object`

          - `type: "thinking"`

            default: thinking

          - `signature: string`

            A value used to verify that this thinking block was generated by Claude when it is passed back to the API.

            This is an opaque field and should not be interpreted or parsed. When passing thinking blocks back to the API (required when using tools with extended thinking), pass them back exactly as received, with this field intact.

            See [extended thinking](https://platform.claude.com/docs/en/build-with-claude/extended-thinking?sdk=http) for details.

          - `thinking: string`

            The text of Claude's thinking process for this block.

        - `BetaRedactedThinkingBlock object`

          - `type: "redacted_thinking"`

            default: redacted_thinking

          - `data: string`

            The contents of this redacted thinking block, returned when portions of the model's thinking were safety-redacted. This field is opaque and encrypted, with no readable content.

            Pass `redacted_thinking` blocks back to the API unchanged when continuing a multi-turn conversation.

            See [extended thinking](https://platform.claude.com/docs/en/build-with-claude/extended-thinking?sdk=http#redacted-thinking-blocks) for details.

        - `BetaToolUseBlock object`

          - `type: "tool_use"`

            default: tool_use

          - `id: string`

            pattern: ^[a-zA-Z0-9_-]+$

          - `input: map[unknown]`

          - `name: string`

            minLength: 1

          - `caller: optional BetaDirectCaller or BetaServerToolCaller or BetaServerToolCaller20260120`

            - `BetaDirectCaller object`

              Tool invocation directly from the model.

              - `type: "direct"`

            - `BetaServerToolCaller object`

              Tool invocation generated by a server-side tool.

              - `type: "code_execution_20250825"`

              - `tool_id: string`

                pattern: ^srvtoolu_[a-zA-Z0-9_]+$

            - `BetaServerToolCaller20260120 object`

              - `type: "code_execution_20260120"`

              - `tool_id: string`

                pattern: ^srvtoolu_[a-zA-Z0-9_]+$

          - `toolset_name: optional string or null`

            For a toolset member tool_use, the toolset family.

            minLength: 1, maxLength: 64, pattern: ^[a-zA-Z0-9_-]+$

        - `BetaServerToolUseBlock object`

          - `type: "server_tool_use"`

            default: server_tool_use

          - `id: string`

            pattern: ^srvtoolu_[a-zA-Z0-9_]+$

          - `input: map[unknown]`

          - `name: "advisor" or "web_search" or "web_fetch" or 5 more`

            - `"advisor"`

            - `"web_search"`

            - `"web_fetch"`

            - `"code_execution"`

            - `"bash_code_execution"`

            - `"text_editor_code_execution"`

            - `"tool_search_tool_regex"`

            - `"tool_search_tool_bm25"`

          - `caller: optional BetaDirectCaller or BetaServerToolCaller or BetaServerToolCaller20260120`

            - `BetaDirectCaller object`

              Tool invocation directly from the model.

            - `BetaServerToolCaller object`

              Tool invocation generated by a server-side tool.

            - `BetaServerToolCaller20260120 object`

        - `BetaWebSearchToolResultBlock object`

          - `type: "web_search_tool_result"`

            default: web_search_tool_result

          - `content: BetaWebSearchToolResultBlockContent`

            - `BetaWebSearchToolResultErrorObject object`

              - `type: "web_search_tool_result_error"`

                default: web_search_tool_result_error

              - `error_code: BetaWebSearchToolResultErrorCode`

                - `"invalid_tool_input"`

                - `"unavailable"`

                - `"max_uses_exceeded"`

                - `"too_many_requests"`

                - `"query_too_long"`

                - `"request_too_large"`

            - `array of BetaWebSearchResultBlock`

              - `type: "web_search_result"`

                default: web_search_result

              - `encrypted_content: string`

              - `page_age: string or null`

              - `title: string`

              - `url: string`

          - `tool_use_id: string`

            pattern: ^srvtoolu_[a-zA-Z0-9_]+$

          - `caller: optional BetaDirectCaller or BetaServerToolCaller or BetaServerToolCaller20260120`

            - `BetaDirectCaller object`

              Tool invocation directly from the model.

            - `BetaServerToolCaller object`

              Tool invocation generated by a server-side tool.

            - `BetaServerToolCaller20260120 object`

        - `BetaWebFetchToolResultBlock object`

          - `type: "web_fetch_tool_result"`

            default: web_fetch_tool_result

          - `content: BetaWebFetchToolResultErrorBlock or BetaWebFetchBlock`

            - `BetaWebFetchToolResultErrorBlock object`

              - `type: "web_fetch_tool_result_error"`

                default: web_fetch_tool_result_error

              - `error_code: BetaWebFetchToolResultErrorCode`

                - `"invalid_tool_input"`

                - `"url_too_long"`

                - `"url_not_allowed"`

                - `"url_not_in_prior_context"`

                - `"url_not_accessible"`

                - `"unsupported_content_type"`

                - `"too_many_requests"`

                - `"max_uses_exceeded"`

                - `"unavailable"`

                - `"content_too_large"`

            - `BetaWebFetchBlock object`

              - `type: "web_fetch_result"`

                default: web_fetch_result

              - `content: BetaDocumentBlock`

                - `type: "document"`

                  default: document

                - `citations: BetaCitationConfig or null`

                  Citation configuration for the document

                  - `enabled: boolean`

                    default: false

                - `source: BetaBase64PDFSource or BetaPlainTextSource`

                  - `BetaBase64PDFSource object`

                    - `type: "base64"`

                    - `data: string`

                      format: byte

                    - `media_type: "application/pdf"`

                  - `BetaPlainTextSource object`

                    - `type: "text"`

                    - `data: string`

                    - `media_type: "text/plain"`

                - `title: string or null`

                  The title of the document

              - `retrieved_at: string or null`

                ISO 8601 timestamp when the content was retrieved

              - `url: string`

                Fetched content URL

          - `tool_use_id: string`

            pattern: ^srvtoolu_[a-zA-Z0-9_]+$

          - `caller: optional BetaDirectCaller or BetaServerToolCaller or BetaServerToolCaller20260120`

            - `BetaDirectCaller object`

              Tool invocation directly from the model.

            - `BetaServerToolCaller object`

              Tool invocation generated by a server-side tool.

            - `BetaServerToolCaller20260120 object`

        - `BetaAdvisorToolResultBlock object`

          - `type: "advisor_tool_result"`

            default: advisor_tool_result

          - `content: BetaAdvisorToolResultErrorObject or BetaAdvisorResultBlock or BetaAdvisorRedactedResultBlock`

            - `BetaAdvisorToolResultErrorObject object`

              - `type: "advisor_tool_result_error"`

                default: advisor_tool_result_error

              - `error_code: "max_uses_exceeded" or "prompt_too_long" or "too_many_requests" or 4 more`

                - `"max_uses_exceeded"`

                - `"prompt_too_long"`

                - `"too_many_requests"`

                - `"overloaded"`

                - `"unavailable"`

                - `"execution_time_exceeded"`

                - `"model_not_found"`

            - `BetaAdvisorResultBlock object`

              - `type: "advisor_result"`

                default: advisor_result

              - `stop_reason: string or null`

                The advisor sub-inference's stop reason (same values as the top-level message `stop_reason`). `max_tokens` indicates the advisor's output was truncated at the tool's `max_tokens` value or the advisor model's policy cap.

              - `text: string`

            - `BetaAdvisorRedactedResultBlock object`

              - `type: "advisor_redacted_result"`

                default: advisor_redacted_result

              - `encrypted_content: string`

                Opaque blob containing the advisor's output. Round-trip verbatim; do not inspect or modify.

              - `stop_reason: string or null`

                The advisor sub-inference's stop reason (same values as the top-level message `stop_reason`).

          - `tool_use_id: string`

            pattern: ^srvtoolu_[a-zA-Z0-9_]+$

        - `BetaCodeExecutionToolResultBlock object`

          - `type: "code_execution_tool_result"`

            default: code_execution_tool_result

          - `content: BetaCodeExecutionToolResultBlockContent`

            - `BetaCodeExecutionToolResultErrorObject object`

              - `type: "code_execution_tool_result_error"`

                default: code_execution_tool_result_error

              - `error_code: BetaCodeExecutionToolResultErrorCode`

                - `"invalid_tool_input"`

                - `"unavailable"`

                - `"too_many_requests"`

                - `"execution_time_exceeded"`

            - `BetaCodeExecutionResultBlock object`

              - `type: "code_execution_result"`

                default: code_execution_result

              - `content: array of BetaCodeExecutionOutputBlock`

                - `type: "code_execution_output"`

                  default: code_execution_output

                - `file_id: string`

              - `return_code: number`

              - `stderr: string`

              - `stdout: string`

            - `BetaEncryptedCodeExecutionResultBlock object`

              The output and exit code of Python code that Claude ran with the code execution tool, with standard output in encrypted form.

              The API returns this block in place of `code_execution_result` when the code called the web search tool.

              See the [programmatic tool calling guide](https://platform.claude.com/docs/en/agents-and-tools/tool-use/programmatic-tool-calling?sdk=http) to learn more about programmatic tool calling.

              - `type: "encrypted_code_execution_result"`

                default: encrypted_code_execution_result

              - `content: array of BetaCodeExecutionOutputBlock`

                - `type: "code_execution_output"`

                  default: code_execution_output

                - `file_id: string`

              - `encrypted_stdout: string`

              - `return_code: number`

              - `stderr: string`

          - `tool_use_id: string`

            pattern: ^srvtoolu_[a-zA-Z0-9_]+$

        - `BetaBashCodeExecutionToolResultBlock object`

          - `type: "bash_code_execution_tool_result"`

            default: bash_code_execution_tool_result

          - `content: BetaBashCodeExecutionToolResultErrorObject or BetaBashCodeExecutionResultBlock`

            - `BetaBashCodeExecutionToolResultErrorObject object`

              - `type: "bash_code_execution_tool_result_error"`

                default: bash_code_execution_tool_result_error

              - `error_code: "invalid_tool_input" or "unavailable" or "too_many_requests" or 2 more`

                - `"invalid_tool_input"`

                - `"unavailable"`

                - `"too_many_requests"`

                - `"execution_time_exceeded"`

                - `"output_file_too_large"`

            - `BetaBashCodeExecutionResultBlock object`

              - `type: "bash_code_execution_result"`

                default: bash_code_execution_result

              - `content: array of BetaBashCodeExecutionOutputBlock`

                - `type: "bash_code_execution_output"`

                  default: bash_code_execution_output

                - `file_id: string`

              - `return_code: number`

              - `stderr: string`

              - `stdout: string`

          - `tool_use_id: string`

            pattern: ^srvtoolu_[a-zA-Z0-9_]+$

        - `BetaTextEditorCodeExecutionToolResultBlock object`

          - `type: "text_editor_code_execution_tool_result"`

            default: text_editor_code_execution_tool_result

          - `content: BetaTextEditorCodeExecutionToolResultErrorObject or BetaTextEditorCodeExecutionViewResultBlock or BetaTextEditorCodeExecutionCreateResultBlock or BetaTextEditorCodeExecutionStrReplaceResultBlock`

            - `BetaTextEditorCodeExecutionToolResultErrorObject object`

              - `type: "text_editor_code_execution_tool_result_error"`

                default: text_editor_code_execution_tool_result_error

              - `error_code: "invalid_tool_input" or "unavailable" or "too_many_requests" or 2 more`

                - `"invalid_tool_input"`

                - `"unavailable"`

                - `"too_many_requests"`

                - `"execution_time_exceeded"`

                - `"file_not_found"`

              - `error_message: string or null`

            - `BetaTextEditorCodeExecutionViewResultBlock object`

              - `type: "text_editor_code_execution_view_result"`

                default: text_editor_code_execution_view_result

              - `content: string`

              - `file_type: "text" or "image" or "pdf"`

                - `"text"`

                - `"image"`

                - `"pdf"`

              - `num_lines: number or null`

              - `start_line: number or null`

              - `total_lines: number or null`

            - `BetaTextEditorCodeExecutionCreateResultBlock object`

              - `type: "text_editor_code_execution_create_result"`

                default: text_editor_code_execution_create_result

              - `is_file_update: boolean`

            - `BetaTextEditorCodeExecutionStrReplaceResultBlock object`

              - `type: "text_editor_code_execution_str_replace_result"`

                default: text_editor_code_execution_str_replace_result

              - `lines: array of string or null`

              - `new_lines: number or null`

              - `new_start: number or null`

              - `old_lines: number or null`

              - `old_start: number or null`

          - `tool_use_id: string`

            pattern: ^srvtoolu_[a-zA-Z0-9_]+$

        - `BetaToolSearchToolResultBlock object`

          - `type: "tool_search_tool_result"`

            default: tool_search_tool_result

          - `content: BetaToolSearchToolResultErrorObject or BetaToolSearchToolSearchResultBlock`

            - `BetaToolSearchToolResultErrorObject object`

              - `type: "tool_search_tool_result_error"`

                default: tool_search_tool_result_error

              - `error_code: "invalid_tool_input" or "unavailable" or "too_many_requests" or "execution_time_exceeded"`

                - `"invalid_tool_input"`

                - `"unavailable"`

                - `"too_many_requests"`

                - `"execution_time_exceeded"`

              - `error_message: string or null`

            - `BetaToolSearchToolSearchResultBlock object`

              - `type: "tool_search_tool_search_result"`

                default: tool_search_tool_search_result

              - `tool_references: array of BetaToolReferenceBlock`

                - `type: "tool_reference"`

                  default: tool_reference

                - `tool_name: string`

                  minLength: 1, maxLength: 256, pattern: ^[a-zA-Z0-9_-]{1,256}$

          - `tool_use_id: string`

            pattern: ^srvtoolu_[a-zA-Z0-9_]+$

        - `BetaMCPToolUseBlock object`

          - `type: "mcp_tool_use"`

            default: mcp_tool_use

          - `id: string`

            pattern: ^[a-zA-Z0-9_-]+$

          - `input: map[unknown]`

          - `name: string`

            The name of the MCP tool

          - `server_name: string`

            The name of the MCP server

        - `BetaMCPToolResultBlock object`

          - `type: "mcp_tool_result"`

            default: mcp_tool_result

          - `content: string or array of BetaMCPToolResultContent`

            - `string`

            - `BetaMCPToolResultBlockContent = array of BetaMCPToolResultContent`

              - `BetaTextBlock object`

              - `BetaMCPToolResultImageBlock object`

                An image that an MCP tool returned. A `text` block takes the place of an image that is left out.

                - `type: "image"`

                  default: image

                - `source: BetaBase64ImageSource`

                  The image's media type and base64 data.

                  - `BetaBase64ImageSource object`

                    - `type: "base64"`

                    - `data: string`

                      format: byte

                    - `media_type: "image/jpeg" or "image/png" or "image/gif" or "image/webp"`

                      - `"image/jpeg"`

                      - `"image/png"`

                      - `"image/gif"`

                      - `"image/webp"`

          - `is_error: boolean`

            default: false

          - `tool_use_id: string`

            pattern: ^[a-zA-Z0-9_-]+$

        - `BetaContainerUploadBlock object`

          Response model for a file uploaded to the container.

          - `type: "container_upload"`

            default: container_upload

          - `file_id: string`

        - `BetaCompactionBlock object`

          A summary that stands in for the messages it summarizes.

          A block that carries a `signature` (the compact-2026-09-04 beta) never has
          null content. A block without a `signature` has null content when no
          summary was produced. A block with null content can be sent back as
          returned, and the server ignores it.

          - `type: "compaction"`

            default: compaction

          - `content: string or null`

            The summary text, or null when no summary was produced. Never null on a block that carries a `signature`.

          - `encrypted_content: string or null`

            Opaque metadata from prior compaction, to be round-tripped verbatim

          - `signature: optional string or null`

            Signature over the summary, to be sent back with the block verbatim

          - `tool_changes: optional array of BetaResponseToolAdditionBlock or BetaResponseToolRemovalBlock or null`

            Under compact-2026-09-04, the `tool_addition` and `tool_removal` blocks that take the request's `tools` to the tool set in effect when the summarized messages end. Absent, never `[]`, when those messages held no tool block or the server did not record the changes. The request's `tools` then apply after the summary, and a caller that still needs the changes sends them itself in a `role: "system"` message after the block. Send the block back unchanged. `null` and `[]` sent back mean absent.

            - `BetaResponseToolAdditionBlock object`

              An entry of a `compaction` block's `tool_changes`: a tool the
              compacted range made available, as a reference to a `tools` entry or
              MCP toolset, or as the tool definition in effect at the end of the
              range, by value. Send it back unchanged.

              - `type: "tool_addition"`

                default: tool_addition

              - `tool: BetaResponseToolChangeToolReference or BetaResponseToolChangeMCPToolReference or BetaResponseToolChangeMCPToolsetReference or BetaToolChangeToolDefinition`

                The tool made available: a reference to a `tools` entry or MCP toolset, or a `tool_definition` carrying the definition by value.

                - `BetaResponseToolChangeToolReference object`

                  Reference to a single tool, by the name the model uses to call it, as
                  a `compaction` block's `tool_changes` entry reports it: a tool
                  declared in `tools` or defined by an earlier `tool_addition` block.
                  Send it back unchanged with the block.

                  - `type: "tool_reference"`

                    default: tool_reference

                  - `name: string`

                - `BetaResponseToolChangeMCPToolReference object`

                  Reference to a single MCP tool, by its server and its name on that
                  server, as a `compaction` block's `tool_changes` entry reports it.
                  Send it back unchanged with the block.

                  - `type: "mcp_tool_reference"`

                    default: mcp_tool_reference

                  - `name: string`

                  - `server_name: string`

                - `BetaResponseToolChangeMCPToolsetReference object`

                  Reference to every tool in the named MCP server's toolset, as a
                  `compaction` block's `tool_changes` entry reports it. Send it back
                  unchanged with the block.

                  - `type: "mcp_toolset_reference"`

                    default: mcp_toolset_reference

                  - `server_name: string`

                - `BetaToolChangeToolDefinition object`

                  A tool defined by value, as a `compaction` block's `tool_changes` entry
                  reports it: `definition` is the tool's definition as it was sent, in the
                  form of a `tools` entry, without `cache_control`. Send it back unchanged
                  with the block.

                  - `type: "tool_definition"`

                    default: tool_definition

                  - `definition: BetaResponseToolUnion`

                    - `BetaResponseTool object`

                      A custom tool definition, as sent.

                      - `type: optional "custom" or null`

                      - `input_schema: BetaResponseToolInputSchema`

                        [JSON schema](https://json-schema.org/draft/2020-12) for this tool's input.

                        This defines the shape of the `input` that your tool accepts and that the model will produce.

                        - `type: "object"`

                        - `properties: optional map[unknown] or null`

                        - `required: optional array of string or null`

                      - `name: string`

                        Name of the tool.

                        This is how the tool will be called by the model and in `tool_use` blocks.

                        minLength: 1, maxLength: 128, pattern: ^[a-zA-Z0-9_-]{1,128}$

                      - `allowed_callers: optional array of "direct" or "code_execution_20250825" or "code_execution_20260120" or "code_execution_20260521"`

                        - `"direct"`

                        - `"code_execution_20250825"`

                        - `"code_execution_20260120"`

                        - `"code_execution_20260521"`

                      - `defer_loading: optional boolean`

                        If true, tool will not be included in initial system prompt. Only loaded when returned via tool_reference from tool search.

                      - `description: optional string`

                        Description of what this tool does.

                        Tool descriptions should be as detailed as possible. The more information that the model has about what the tool is and how to use it, the better it will perform. You can use natural language descriptions to reinforce important aspects of the tool input JSON schema.

                      - `eager_input_streaming: optional boolean or null`

                        Enable eager input streaming for this tool. When true, tool input parameters will be streamed incrementally as they are generated, and types will be inferred on-the-fly rather than buffering the full JSON output. When false, streaming is disabled for this tool even if the fine-grained-tool-streaming beta is active. When null (default), uses the default behavior based on beta headers.

                      - `input_examples: optional array of map[unknown]`

                      - `strict: optional boolean`

                        When true, guarantees schema validation on tool names and inputs

                    - `BetaToolBash20241022 object`

                      - `type: "bash_20241022"`

                      - `name: "bash"`

                        Name of the tool.

                        This is how the tool will be called by the model and in `tool_use` blocks.

                      - `allowed_callers: optional array of "direct" or "code_execution_20250825" or "code_execution_20260120" or "code_execution_20260521"`

                        - `"direct"`

                        - `"code_execution_20250825"`

                        - `"code_execution_20260120"`

                        - `"code_execution_20260521"`

                      - `cache_control: optional BetaCacheControlEphemeral or null`

                        Create a cache control breakpoint at this content block.

                        - `type: "ephemeral"`

                        - `ttl: optional "5m" or "1h"`

                          The time-to-live for the cache control breakpoint.

                          This may be one the following values:

                          - `5m`: 5 minutes
                          - `1h`: 1 hour

                          Defaults to `5m`. See [prompt caching pricing](https://platform.claude.com/docs/en/build-with-claude/prompt-caching?sdk=http) for details.

                          - `"5m"`

                          - `"1h"`

                      - `defer_loading: optional boolean`

                        If true, tool will not be included in initial system prompt. Only loaded when returned via tool_reference from tool search.

                      - `input_examples: optional array of map[unknown]`

                      - `strict: optional boolean`

                        When true, guarantees schema validation on tool names and inputs

                    - `BetaToolBash20250124 object`

                      - `type: "bash_20250124"`

                      - `name: "bash"`

                        Name of the tool.

                        This is how the tool will be called by the model and in `tool_use` blocks.

                      - `allowed_callers: optional array of "direct" or "code_execution_20250825" or "code_execution_20260120" or "code_execution_20260521"`

                        - `"direct"`

                        - `"code_execution_20250825"`

                        - `"code_execution_20260120"`

                        - `"code_execution_20260521"`

                      - `cache_control: optional BetaCacheControlEphemeral or null`

                        Create a cache control breakpoint at this content block.

                      - `defer_loading: optional boolean`

                        If true, tool will not be included in initial system prompt. Only loaded when returned via tool_reference from tool search.

                      - `input_examples: optional array of map[unknown]`

                      - `strict: optional boolean`

                        When true, guarantees schema validation on tool names and inputs

                    - `BetaCodeExecutionTool20250522 object`

                      - `type: "code_execution_20250522"`

                      - `name: "code_execution"`

                        Name of the tool.

                        This is how the tool will be called by the model and in `tool_use` blocks.

                      - `allowed_callers: optional array of "direct" or "code_execution_20250825" or "code_execution_20260120" or "code_execution_20260521"`

                        - `"direct"`

                        - `"code_execution_20250825"`

                        - `"code_execution_20260120"`

                        - `"code_execution_20260521"`

                      - `cache_control: optional BetaCacheControlEphemeral or null`

                        Create a cache control breakpoint at this content block.

                      - `defer_loading: optional boolean`

                        If true, tool will not be included in initial system prompt. Only loaded when returned via tool_reference from tool search.

                      - `strict: optional boolean`

                        When true, guarantees schema validation on tool names and inputs

                    - `BetaCodeExecutionTool20250825 object`

                      - `type: "code_execution_20250825"`

                      - `name: "code_execution"`

                        Name of the tool.

                        This is how the tool will be called by the model and in `tool_use` blocks.

                      - `allowed_callers: optional array of "direct" or "code_execution_20250825" or "code_execution_20260120" or "code_execution_20260521"`

                        - `"direct"`

                        - `"code_execution_20250825"`

                        - `"code_execution_20260120"`

                        - `"code_execution_20260521"`

                      - `cache_control: optional BetaCacheControlEphemeral or null`

                        Create a cache control breakpoint at this content block.

                      - `defer_loading: optional boolean`

                        If true, tool will not be included in initial system prompt. Only loaded when returned via tool_reference from tool search.

                      - `strict: optional boolean`

                        When true, guarantees schema validation on tool names and inputs

                    - `BetaCodeExecutionTool20260120 object`

                      A `tools` entry for the code execution tool, version `code_execution_20260120`. It adds REPL state persistence to version `code_execution_20250825`.

                      REPL state persistence applies with programmatic tool calling. With it, the Python interpreter state, such as variable bindings, persists across requests that reuse the container.

                      See the [code execution tool guide](https://platform.claude.com/docs/en/agents-and-tools/tool-use/code-execution-tool?sdk=http#tool-versions) to learn what each tool version adds.

                      - `type: "code_execution_20260120"`

                      - `name: "code_execution"`

                        Name of the tool.

                        This is how the tool will be called by the model and in `tool_use` blocks.

                      - `allowed_callers: optional array of "direct" or "code_execution_20250825" or "code_execution_20260120" or "code_execution_20260521"`

                        - `"direct"`

                        - `"code_execution_20250825"`

                        - `"code_execution_20260120"`

                        - `"code_execution_20260521"`

                      - `cache_control: optional BetaCacheControlEphemeral or null`

                        Create a cache control breakpoint at this content block.

                      - `defer_loading: optional boolean`

                        If true, tool will not be included in initial system prompt. Only loaded when returned via tool_reference from tool search.

                      - `strict: optional boolean`

                        When true, guarantees schema validation on tool names and inputs

                    - `BetaCodeExecutionTool20260521 object`

                      Code execution tool with REPL state persistence.

                      - `type: "code_execution_20260521"`

                      - `name: "code_execution"`

                        Name of the tool.

                        This is how the tool will be called by the model and in `tool_use` blocks.

                      - `allowed_callers: optional array of "direct" or "code_execution_20250825" or "code_execution_20260120" or "code_execution_20260521"`

                        - `"direct"`

                        - `"code_execution_20250825"`

                        - `"code_execution_20260120"`

                        - `"code_execution_20260521"`

                      - `cache_control: optional BetaCacheControlEphemeral or null`

                        Create a cache control breakpoint at this content block.

                      - `defer_loading: optional boolean`

                        If true, tool will not be included in initial system prompt. Only loaded when returned via tool_reference from tool search.

                      - `strict: optional boolean`

                        When true, guarantees schema validation on tool names and inputs

                    - `BetaBrowserToolset20260801 object`

                      The browser toolset: a single `tools[]` entry (carrying no
                      `name`) that declares the browser tool family. The model is served
                      the family's tool with any members disabled via `configs` removed
                      from its schema.

                      - `type: "browser_toolset_20260801"`

                      - `cache_control: optional BetaCacheControlEphemeral or null`

                        Create a cache control breakpoint at this content block.

                      - `configs: optional BetaBrowserToolsetConfigs or null`

                        Sparse per-member overrides, keyed by member name. Absent, null, and {} are equivalent; a member's defaults apply wherever its key is absent.

                        - `type: optional BetaBrowserTypeConfig or null`

                          `type`'s config overrides.

                          - `defer_loading: optional boolean or null`

                            Defer loading for this member. Must resolve to the same value on every enabled member of the toolset.

                          - `enabled: optional boolean or null`

                            Whether this member is offered to the model. Default is per member, per the toolset's documentation. A member whose enabled resolves false is withheld from the served schema.

                        - `close_tab: optional BetaBrowserCloseTabConfig or null`

                          `close_tab`'s config overrides.

                          - `defer_loading: optional boolean or null`

                            Defer loading for this member. Must resolve to the same value on every enabled member of the toolset.

                          - `enabled: optional boolean or null`

                            Whether this member is offered to the model. Default is per member, per the toolset's documentation. A member whose enabled resolves false is withheld from the served schema.

                        - `double_click: optional BetaBrowserDoubleClickConfig or null`

                          `double_click`'s config overrides.

                          - `defer_loading: optional boolean or null`

                            Defer loading for this member. Must resolve to the same value on every enabled member of the toolset.

                          - `enabled: optional boolean or null`

                            Whether this member is offered to the model. Default is per member, per the toolset's documentation. A member whose enabled resolves false is withheld from the served schema.

                        - `file_upload: optional BetaBrowserFileUploadConfig or null`

                          `file_upload`'s config overrides.

                          - `defer_loading: optional boolean or null`

                            Defer loading for this member. Must resolve to the same value on every enabled member of the toolset.

                          - `enabled: optional boolean or null`

                            Whether this member is offered to the model. Default is per member, per the toolset's documentation. A member whose enabled resolves false is withheld from the served schema.

                        - `find: optional BetaBrowserFindConfig or null`

                          `find`'s config overrides.

                          - `defer_loading: optional boolean or null`

                            Defer loading for this member. Must resolve to the same value on every enabled member of the toolset.

                          - `enabled: optional boolean or null`

                            Whether this member is offered to the model. Default is per member, per the toolset's documentation. A member whose enabled resolves false is withheld from the served schema.

                        - `form_input: optional BetaBrowserFormInputConfig or null`

                          `form_input`'s config overrides.

                          - `defer_loading: optional boolean or null`

                            Defer loading for this member. Must resolve to the same value on every enabled member of the toolset.

                          - `enabled: optional boolean or null`

                            Whether this member is offered to the model. Default is per member, per the toolset's documentation. A member whose enabled resolves false is withheld from the served schema.

                        - `get_page_text: optional BetaBrowserGetPageTextConfig or null`

                          `get_page_text`'s config overrides.

                          - `defer_loading: optional boolean or null`

                            Defer loading for this member. Must resolve to the same value on every enabled member of the toolset.

                          - `enabled: optional boolean or null`

                            Whether this member is offered to the model. Default is per member, per the toolset's documentation. A member whose enabled resolves false is withheld from the served schema.

                        - `hold_key: optional BetaBrowserHoldKeyConfig or null`

                          `hold_key`'s config overrides.

                          - `defer_loading: optional boolean or null`

                            Defer loading for this member. Must resolve to the same value on every enabled member of the toolset.

                          - `enabled: optional boolean or null`

                            Whether this member is offered to the model. Default is per member, per the toolset's documentation. A member whose enabled resolves false is withheld from the served schema.

                        - `hover: optional BetaBrowserHoverConfig or null`

                          `hover`'s config overrides.

                          - `defer_loading: optional boolean or null`

                            Defer loading for this member. Must resolve to the same value on every enabled member of the toolset.

                          - `enabled: optional boolean or null`

                            Whether this member is offered to the model. Default is per member, per the toolset's documentation. A member whose enabled resolves false is withheld from the served schema.

                        - `javascript_exec: optional BetaBrowserJavaScriptExecConfig or null`

                          `javascript_exec`'s config overrides.

                          - `defer_loading: optional boolean or null`

                            Defer loading for this member. Must resolve to the same value on every enabled member of the toolset.

                          - `enabled: optional boolean or null`

                            Whether this member is offered to the model. Default is per member, per the toolset's documentation. A member whose enabled resolves false is withheld from the served schema.

                        - `key: optional BetaBrowserKeyConfig or null`

                          `key`'s config overrides.

                          - `defer_loading: optional boolean or null`

                            Defer loading for this member. Must resolve to the same value on every enabled member of the toolset.

                          - `enabled: optional boolean or null`

                            Whether this member is offered to the model. Default is per member, per the toolset's documentation. A member whose enabled resolves false is withheld from the served schema.

                        - `left_click: optional BetaBrowserLeftClickConfig or null`

                          `left_click`'s config overrides.

                          - `defer_loading: optional boolean or null`

                            Defer loading for this member. Must resolve to the same value on every enabled member of the toolset.

                          - `enabled: optional boolean or null`

                            Whether this member is offered to the model. Default is per member, per the toolset's documentation. A member whose enabled resolves false is withheld from the served schema.

                        - `left_click_drag: optional BetaBrowserLeftClickDragConfig or null`

                          `left_click_drag`'s config overrides.

                          - `defer_loading: optional boolean or null`

                            Defer loading for this member. Must resolve to the same value on every enabled member of the toolset.

                          - `enabled: optional boolean or null`

                            Whether this member is offered to the model. Default is per member, per the toolset's documentation. A member whose enabled resolves false is withheld from the served schema.

                        - `left_mouse_down: optional BetaBrowserLeftMouseDownConfig or null`

                          `left_mouse_down`'s config overrides.

                          - `defer_loading: optional boolean or null`

                            Defer loading for this member. Must resolve to the same value on every enabled member of the toolset.

                          - `enabled: optional boolean or null`

                            Whether this member is offered to the model. Default is per member, per the toolset's documentation. A member whose enabled resolves false is withheld from the served schema.

                        - `left_mouse_up: optional BetaBrowserLeftMouseUpConfig or null`

                          `left_mouse_up`'s config overrides.

                          - `defer_loading: optional boolean or null`

                            Defer loading for this member. Must resolve to the same value on every enabled member of the toolset.

                          - `enabled: optional boolean or null`

                            Whether this member is offered to the model. Default is per member, per the toolset's documentation. A member whose enabled resolves false is withheld from the served schema.

                        - `list_tabs: optional BetaBrowserListTabsConfig or null`

                          `list_tabs`'s config overrides.

                          - `defer_loading: optional boolean or null`

                            Defer loading for this member. Must resolve to the same value on every enabled member of the toolset.

                          - `enabled: optional boolean or null`

                            Whether this member is offered to the model. Default is per member, per the toolset's documentation. A member whose enabled resolves false is withheld from the served schema.

                        - `middle_click: optional BetaBrowserMiddleClickConfig or null`

                          `middle_click`'s config overrides.

                          - `defer_loading: optional boolean or null`

                            Defer loading for this member. Must resolve to the same value on every enabled member of the toolset.

                          - `enabled: optional boolean or null`

                            Whether this member is offered to the model. Default is per member, per the toolset's documentation. A member whose enabled resolves false is withheld from the served schema.

                        - `mouse_move: optional BetaBrowserMouseMoveConfig or null`

                          `mouse_move`'s config overrides.

                          - `defer_loading: optional boolean or null`

                            Defer loading for this member. Must resolve to the same value on every enabled member of the toolset.

                          - `enabled: optional boolean or null`

                            Whether this member is offered to the model. Default is per member, per the toolset's documentation. A member whose enabled resolves false is withheld from the served schema.

                        - `navigate: optional BetaBrowserNavigateConfig or null`

                          `navigate`'s config overrides.

                          - `defer_loading: optional boolean or null`

                            Defer loading for this member. Must resolve to the same value on every enabled member of the toolset.

                          - `enabled: optional boolean or null`

                            Whether this member is offered to the model. Default is per member, per the toolset's documentation. A member whose enabled resolves false is withheld from the served schema.

                        - `new_tab: optional BetaBrowserNewTabConfig or null`

                          `new_tab`'s config overrides.

                          - `defer_loading: optional boolean or null`

                            Defer loading for this member. Must resolve to the same value on every enabled member of the toolset.

                          - `enabled: optional boolean or null`

                            Whether this member is offered to the model. Default is per member, per the toolset's documentation. A member whose enabled resolves false is withheld from the served schema.

                        - `read_console: optional BetaBrowserReadConsoleConfig or null`

                          `read_console`'s config overrides.

                          - `defer_loading: optional boolean or null`

                            Defer loading for this member. Must resolve to the same value on every enabled member of the toolset.

                          - `enabled: optional boolean or null`

                            Whether this member is offered to the model. Default is per member, per the toolset's documentation. A member whose enabled resolves false is withheld from the served schema.

                        - `read_network: optional BetaBrowserReadNetworkConfig or null`

                          `read_network`'s config overrides.

                          - `defer_loading: optional boolean or null`

                            Defer loading for this member. Must resolve to the same value on every enabled member of the toolset.

                          - `enabled: optional boolean or null`

                            Whether this member is offered to the model. Default is per member, per the toolset's documentation. A member whose enabled resolves false is withheld from the served schema.

                        - `read_page: optional BetaBrowserReadPageConfig or null`

                          `read_page`'s config overrides.

                          - `defer_loading: optional boolean or null`

                            Defer loading for this member. Must resolve to the same value on every enabled member of the toolset.

                          - `enabled: optional boolean or null`

                            Whether this member is offered to the model. Default is per member, per the toolset's documentation. A member whose enabled resolves false is withheld from the served schema.

                        - `right_click: optional BetaBrowserRightClickConfig or null`

                          `right_click`'s config overrides.

                          - `defer_loading: optional boolean or null`

                            Defer loading for this member. Must resolve to the same value on every enabled member of the toolset.

                          - `enabled: optional boolean or null`

                            Whether this member is offered to the model. Default is per member, per the toolset's documentation. A member whose enabled resolves false is withheld from the served schema.

                        - `screenshot: optional BetaBrowserScreenshotConfig or null`

                          `screenshot`'s config overrides.

                          - `defer_loading: optional boolean or null`

                            Defer loading for this member. Must resolve to the same value on every enabled member of the toolset.

                          - `enabled: optional boolean or null`

                            Whether this member is offered to the model. Default is per member, per the toolset's documentation. A member whose enabled resolves false is withheld from the served schema.

                        - `scroll: optional BetaBrowserScrollConfig or null`

                          `scroll`'s config overrides.

                          - `defer_loading: optional boolean or null`

                            Defer loading for this member. Must resolve to the same value on every enabled member of the toolset.

                          - `enabled: optional boolean or null`

                            Whether this member is offered to the model. Default is per member, per the toolset's documentation. A member whose enabled resolves false is withheld from the served schema.

                        - `scroll_to: optional BetaBrowserScrollToConfig or null`

                          `scroll_to`'s config overrides.

                          - `defer_loading: optional boolean or null`

                            Defer loading for this member. Must resolve to the same value on every enabled member of the toolset.

                          - `enabled: optional boolean or null`

                            Whether this member is offered to the model. Default is per member, per the toolset's documentation. A member whose enabled resolves false is withheld from the served schema.

                        - `switch_tab: optional BetaBrowserSwitchTabConfig or null`

                          `switch_tab`'s config overrides.

                          - `defer_loading: optional boolean or null`

                            Defer loading for this member. Must resolve to the same value on every enabled member of the toolset.

                          - `enabled: optional boolean or null`

                            Whether this member is offered to the model. Default is per member, per the toolset's documentation. A member whose enabled resolves false is withheld from the served schema.

                        - `triple_click: optional BetaBrowserTripleClickConfig or null`

                          `triple_click`'s config overrides.

                          - `defer_loading: optional boolean or null`

                            Defer loading for this member. Must resolve to the same value on every enabled member of the toolset.

                          - `enabled: optional boolean or null`

                            Whether this member is offered to the model. Default is per member, per the toolset's documentation. A member whose enabled resolves false is withheld from the served schema.

                        - `wait: optional BetaBrowserWaitConfig or null`

                          `wait`'s config overrides.

                          - `defer_loading: optional boolean or null`

                            Defer loading for this member. Must resolve to the same value on every enabled member of the toolset.

                          - `enabled: optional boolean or null`

                            Whether this member is offered to the model. Default is per member, per the toolset's documentation. A member whose enabled resolves false is withheld from the served schema.

                        - `zoom: optional BetaBrowserZoomConfig or null`

                          `zoom`'s config overrides.

                          - `defer_loading: optional boolean or null`

                            Defer loading for this member. Must resolve to the same value on every enabled member of the toolset.

                          - `enabled: optional boolean or null`

                            Whether this member is offered to the model. Default is per member, per the toolset's documentation. A member whose enabled resolves false is withheld from the served schema.

                    - `BetaToolComputerUse20241022 object`

                      - `type: "computer_20241022"`

                      - `display_height_px: number`

                        The height of the display in pixels.

                        minimum: 1

                      - `display_width_px: number`

                        The width of the display in pixels.

                        minimum: 1

                      - `name: "computer"`

                        Name of the tool.

                        This is how the tool will be called by the model and in `tool_use` blocks.

                      - `allowed_callers: optional array of "direct" or "code_execution_20250825" or "code_execution_20260120" or "code_execution_20260521"`

                        - `"direct"`

                        - `"code_execution_20250825"`

                        - `"code_execution_20260120"`

                        - `"code_execution_20260521"`

                      - `cache_control: optional BetaCacheControlEphemeral or null`

                        Create a cache control breakpoint at this content block.

                      - `defer_loading: optional boolean`

                        If true, tool will not be included in initial system prompt. Only loaded when returned via tool_reference from tool search.

                      - `display_number: optional number or null`

                        The X11 display number (e.g. 0, 1) for the display.

                        minimum: 0

                      - `input_examples: optional array of map[unknown]`

                      - `strict: optional boolean`

                        When true, guarantees schema validation on tool names and inputs

                    - `BetaMemoryTool20250818 object`

                      - `type: "memory_20250818"`

                      - `name: "memory"`

                        Name of the tool.

                        This is how the tool will be called by the model and in `tool_use` blocks.

                      - `allowed_callers: optional array of "direct" or "code_execution_20250825" or "code_execution_20260120" or "code_execution_20260521"`

                        - `"direct"`

                        - `"code_execution_20250825"`

                        - `"code_execution_20260120"`

                        - `"code_execution_20260521"`

                      - `cache_control: optional BetaCacheControlEphemeral or null`

                        Create a cache control breakpoint at this content block.

                      - `defer_loading: optional boolean`

                        If true, tool will not be included in initial system prompt. Only loaded when returned via tool_reference from tool search.

                      - `input_examples: optional array of map[unknown]`

                      - `strict: optional boolean`

                        When true, guarantees schema validation on tool names and inputs

                    - `BetaToolComputerUse20250124 object`

                      - `type: "computer_20250124"`

                      - `display_height_px: number`

                        The height of the display in pixels.

                        minimum: 1

                      - `display_width_px: number`

                        The width of the display in pixels.

                        minimum: 1

                      - `name: "computer"`

                        Name of the tool.

                        This is how the tool will be called by the model and in `tool_use` blocks.

                      - `allowed_callers: optional array of "direct" or "code_execution_20250825" or "code_execution_20260120" or "code_execution_20260521"`

                        - `"direct"`

                        - `"code_execution_20250825"`

                        - `"code_execution_20260120"`

                        - `"code_execution_20260521"`

                      - `cache_control: optional BetaCacheControlEphemeral or null`

                        Create a cache control breakpoint at this content block.

                      - `defer_loading: optional boolean`

                        If true, tool will not be included in initial system prompt. Only loaded when returned via tool_reference from tool search.

                      - `display_number: optional number or null`

                        The X11 display number (e.g. 0, 1) for the display.

                        minimum: 0

                      - `input_examples: optional array of map[unknown]`

                      - `strict: optional boolean`

                        When true, guarantees schema validation on tool names and inputs

                    - `BetaToolTextEditor20241022 object`

                      - `type: "text_editor_20241022"`

                      - `name: "str_replace_editor"`

                        Name of the tool.

                        This is how the tool will be called by the model and in `tool_use` blocks.

                      - `allowed_callers: optional array of "direct" or "code_execution_20250825" or "code_execution_20260120" or "code_execution_20260521"`

                        - `"direct"`

                        - `"code_execution_20250825"`

                        - `"code_execution_20260120"`

                        - `"code_execution_20260521"`

                      - `cache_control: optional BetaCacheControlEphemeral or null`

                        Create a cache control breakpoint at this content block.

                      - `defer_loading: optional boolean`

                        If true, tool will not be included in initial system prompt. Only loaded when returned via tool_reference from tool search.

                      - `input_examples: optional array of map[unknown]`

                      - `strict: optional boolean`

                        When true, guarantees schema validation on tool names and inputs

                    - `BetaToolComputerUse20251124 object`

                      - `type: "computer_20251124"`

                      - `display_height_px: number`

                        The height of the display in pixels.

                        minimum: 1

                      - `display_width_px: number`

                        The width of the display in pixels.

                        minimum: 1

                      - `name: "computer"`

                        Name of the tool.

                        This is how the tool will be called by the model and in `tool_use` blocks.

                      - `allowed_callers: optional array of "direct" or "code_execution_20250825" or "code_execution_20260120" or "code_execution_20260521"`

                        - `"direct"`

                        - `"code_execution_20250825"`

                        - `"code_execution_20260120"`

                        - `"code_execution_20260521"`

                      - `cache_control: optional BetaCacheControlEphemeral or null`

                        Create a cache control breakpoint at this content block.

                      - `defer_loading: optional boolean`

                        If true, tool will not be included in initial system prompt. Only loaded when returned via tool_reference from tool search.

                      - `display_number: optional number or null`

                        The X11 display number (e.g. 0, 1) for the display.

                        minimum: 0

                      - `enable_zoom: optional boolean`

                        Whether to enable an action to take a zoomed-in screenshot of the screen.

                      - `input_examples: optional array of map[unknown]`

                      - `strict: optional boolean`

                        When true, guarantees schema validation on tool names and inputs

                    - `BetaComputerToolset20260801 object`

                      The computer toolset: a single `tools[]` entry (carrying no
                      `name`) that declares the computer tool family. The model is
                      served the family's tool with any members disabled via `configs`
                      removed from its schema. Every member is enabled by default, zoom
                      included. The single-tool options `display_number` and
                      `enable_zoom` are not fields of a toolset entry — it carries only
                      `type`, `configs`, and `cache_control`; zoom is controlled
                      via `configs.zoom.enabled`.

                      - `type: "computer_toolset_20260801"`

                      - `cache_control: optional BetaCacheControlEphemeral or null`

                        Create a cache control breakpoint at this content block.

                      - `configs: optional BetaComputerToolsetConfigs or null`

                        Sparse per-member overrides, keyed by member name. Absent, null, and {} are equivalent; a member's defaults apply wherever its key is absent.

                        - `type: optional BetaComputerTypeConfig or null`

                          `type`'s config overrides.

                          - `defer_loading: optional boolean or null`

                            Defer loading for this member. Must resolve to the same value on every enabled member of the toolset.

                          - `enabled: optional boolean or null`

                            Whether this member is offered to the model. Default is per member, per the toolset's documentation. A member whose enabled resolves false is withheld from the served schema.

                        - `cursor_position: optional BetaComputerCursorPositionConfig or null`

                          `cursor_position`'s config overrides.

                          - `defer_loading: optional boolean or null`

                            Defer loading for this member. Must resolve to the same value on every enabled member of the toolset.

                          - `enabled: optional boolean or null`

                            Whether this member is offered to the model. Default is per member, per the toolset's documentation. A member whose enabled resolves false is withheld from the served schema.

                        - `double_click: optional BetaComputerDoubleClickConfig or null`

                          `double_click`'s config overrides.

                          - `defer_loading: optional boolean or null`

                            Defer loading for this member. Must resolve to the same value on every enabled member of the toolset.

                          - `enabled: optional boolean or null`

                            Whether this member is offered to the model. Default is per member, per the toolset's documentation. A member whose enabled resolves false is withheld from the served schema.

                        - `hold_key: optional BetaComputerHoldKeyConfig or null`

                          `hold_key`'s config overrides.

                          - `defer_loading: optional boolean or null`

                            Defer loading for this member. Must resolve to the same value on every enabled member of the toolset.

                          - `enabled: optional boolean or null`

                            Whether this member is offered to the model. Default is per member, per the toolset's documentation. A member whose enabled resolves false is withheld from the served schema.

                        - `key: optional BetaComputerKeyConfig or null`

                          `key`'s config overrides.

                          - `defer_loading: optional boolean or null`

                            Defer loading for this member. Must resolve to the same value on every enabled member of the toolset.

                          - `enabled: optional boolean or null`

                            Whether this member is offered to the model. Default is per member, per the toolset's documentation. A member whose enabled resolves false is withheld from the served schema.

                        - `left_click: optional BetaComputerLeftClickConfig or null`

                          `left_click`'s config overrides.

                          - `defer_loading: optional boolean or null`

                            Defer loading for this member. Must resolve to the same value on every enabled member of the toolset.

                          - `enabled: optional boolean or null`

                            Whether this member is offered to the model. Default is per member, per the toolset's documentation. A member whose enabled resolves false is withheld from the served schema.

                        - `left_click_drag: optional BetaComputerLeftClickDragConfig or null`

                          `left_click_drag`'s config overrides.

                          - `defer_loading: optional boolean or null`

                            Defer loading for this member. Must resolve to the same value on every enabled member of the toolset.

                          - `enabled: optional boolean or null`

                            Whether this member is offered to the model. Default is per member, per the toolset's documentation. A member whose enabled resolves false is withheld from the served schema.

                        - `left_mouse_down: optional BetaComputerLeftMouseDownConfig or null`

                          `left_mouse_down`'s config overrides.

                          - `defer_loading: optional boolean or null`

                            Defer loading for this member. Must resolve to the same value on every enabled member of the toolset.

                          - `enabled: optional boolean or null`

                            Whether this member is offered to the model. Default is per member, per the toolset's documentation. A member whose enabled resolves false is withheld from the served schema.

                        - `left_mouse_up: optional BetaComputerLeftMouseUpConfig or null`

                          `left_mouse_up`'s config overrides.

                          - `defer_loading: optional boolean or null`

                            Defer loading for this member. Must resolve to the same value on every enabled member of the toolset.

                          - `enabled: optional boolean or null`

                            Whether this member is offered to the model. Default is per member, per the toolset's documentation. A member whose enabled resolves false is withheld from the served schema.

                        - `middle_click: optional BetaComputerMiddleClickConfig or null`

                          `middle_click`'s config overrides.

                          - `defer_loading: optional boolean or null`

                            Defer loading for this member. Must resolve to the same value on every enabled member of the toolset.

                          - `enabled: optional boolean or null`

                            Whether this member is offered to the model. Default is per member, per the toolset's documentation. A member whose enabled resolves false is withheld from the served schema.

                        - `mouse_move: optional BetaComputerMouseMoveConfig or null`

                          `mouse_move`'s config overrides.

                          - `defer_loading: optional boolean or null`

                            Defer loading for this member. Must resolve to the same value on every enabled member of the toolset.

                          - `enabled: optional boolean or null`

                            Whether this member is offered to the model. Default is per member, per the toolset's documentation. A member whose enabled resolves false is withheld from the served schema.

                        - `right_click: optional BetaComputerRightClickConfig or null`

                          `right_click`'s config overrides.

                          - `defer_loading: optional boolean or null`

                            Defer loading for this member. Must resolve to the same value on every enabled member of the toolset.

                          - `enabled: optional boolean or null`

                            Whether this member is offered to the model. Default is per member, per the toolset's documentation. A member whose enabled resolves false is withheld from the served schema.

                        - `screenshot: optional BetaComputerScreenshotConfig or null`

                          `screenshot`'s config overrides.

                          - `defer_loading: optional boolean or null`

                            Defer loading for this member. Must resolve to the same value on every enabled member of the toolset.

                          - `enabled: optional boolean or null`

                            Whether this member is offered to the model. Default is per member, per the toolset's documentation. A member whose enabled resolves false is withheld from the served schema.

                        - `scroll: optional BetaComputerScrollConfig or null`

                          `scroll`'s config overrides.

                          - `defer_loading: optional boolean or null`

                            Defer loading for this member. Must resolve to the same value on every enabled member of the toolset.

                          - `enabled: optional boolean or null`

                            Whether this member is offered to the model. Default is per member, per the toolset's documentation. A member whose enabled resolves false is withheld from the served schema.

                        - `triple_click: optional BetaComputerTripleClickConfig or null`

                          `triple_click`'s config overrides.

                          - `defer_loading: optional boolean or null`

                            Defer loading for this member. Must resolve to the same value on every enabled member of the toolset.

                          - `enabled: optional boolean or null`

                            Whether this member is offered to the model. Default is per member, per the toolset's documentation. A member whose enabled resolves false is withheld from the served schema.

                        - `wait: optional BetaComputerWaitConfig or null`

                          `wait`'s config overrides.

                          - `defer_loading: optional boolean or null`

                            Defer loading for this member. Must resolve to the same value on every enabled member of the toolset.

                          - `enabled: optional boolean or null`

                            Whether this member is offered to the model. Default is per member, per the toolset's documentation. A member whose enabled resolves false is withheld from the served schema.

                        - `zoom: optional BetaComputerZoomConfig or null`

                          `zoom`'s config overrides.

                          - `defer_loading: optional boolean or null`

                            Defer loading for this member. Must resolve to the same value on every enabled member of the toolset.

                          - `enabled: optional boolean or null`

                            Whether this member is offered to the model. Default is per member, per the toolset's documentation. A member whose enabled resolves false is withheld from the served schema.

                    - `BetaToolTextEditor20250124 object`

                      - `type: "text_editor_20250124"`

                      - `name: "str_replace_editor"`

                        Name of the tool.

                        This is how the tool will be called by the model and in `tool_use` blocks.

                      - `allowed_callers: optional array of "direct" or "code_execution_20250825" or "code_execution_20260120" or "code_execution_20260521"`

                        - `"direct"`

                        - `"code_execution_20250825"`

                        - `"code_execution_20260120"`

                        - `"code_execution_20260521"`

                      - `cache_control: optional BetaCacheControlEphemeral or null`

                        Create a cache control breakpoint at this content block.

                      - `defer_loading: optional boolean`

                        If true, tool will not be included in initial system prompt. Only loaded when returned via tool_reference from tool search.

                      - `input_examples: optional array of map[unknown]`

                      - `strict: optional boolean`

                        When true, guarantees schema validation on tool names and inputs

                    - `BetaToolTextEditor20250429 object`

                      - `type: "text_editor_20250429"`

                      - `name: "str_replace_based_edit_tool"`

                        Name of the tool.

                        This is how the tool will be called by the model and in `tool_use` blocks.

                      - `allowed_callers: optional array of "direct" or "code_execution_20250825" or "code_execution_20260120" or "code_execution_20260521"`

                        - `"direct"`

                        - `"code_execution_20250825"`

                        - `"code_execution_20260120"`

                        - `"code_execution_20260521"`

                      - `cache_control: optional BetaCacheControlEphemeral or null`

                        Create a cache control breakpoint at this content block.

                      - `defer_loading: optional boolean`

                        If true, tool will not be included in initial system prompt. Only loaded when returned via tool_reference from tool search.

                      - `input_examples: optional array of map[unknown]`

                      - `strict: optional boolean`

                        When true, guarantees schema validation on tool names and inputs

                    - `BetaToolTextEditor20250728 object`

                      - `type: "text_editor_20250728"`

                      - `name: "str_replace_based_edit_tool"`

                        Name of the tool.

                        This is how the tool will be called by the model and in `tool_use` blocks.

                      - `allowed_callers: optional array of "direct" or "code_execution_20250825" or "code_execution_20260120" or "code_execution_20260521"`

                        - `"direct"`

                        - `"code_execution_20250825"`

                        - `"code_execution_20260120"`

                        - `"code_execution_20260521"`

                      - `cache_control: optional BetaCacheControlEphemeral or null`

                        Create a cache control breakpoint at this content block.

                      - `defer_loading: optional boolean`

                        If true, tool will not be included in initial system prompt. Only loaded when returned via tool_reference from tool search.

                      - `input_examples: optional array of map[unknown]`

                      - `max_characters: optional number or null`

                        Maximum number of characters to display when viewing a file. If not specified, defaults to displaying the full file.

                        minimum: 1

                      - `strict: optional boolean`

                        When true, guarantees schema validation on tool names and inputs

                    - `BetaWebSearchTool20250305 object`

                      - `type: "web_search_20250305"`

                      - `name: "web_search"`

                        Name of the tool.

                        This is how the tool will be called by the model and in `tool_use` blocks.

                      - `allowed_callers: optional array of "direct" or "code_execution_20250825" or "code_execution_20260120" or "code_execution_20260521"`

                        - `"direct"`

                        - `"code_execution_20250825"`

                        - `"code_execution_20260120"`

                        - `"code_execution_20260521"`

                      - `allowed_domains: optional array of string or null`

                        If provided, only these domains will be included in results. Cannot be used alongside `blocked_domains`.

                      - `blocked_domains: optional array of string or null`

                        If provided, these domains will never appear in results. Cannot be used alongside `allowed_domains`.

                      - `cache_control: optional BetaCacheControlEphemeral or null`

                        Create a cache control breakpoint at this content block.

                      - `defer_loading: optional boolean`

                        If true, tool will not be included in initial system prompt. Only loaded when returned via tool_reference from tool search.

                      - `max_uses: optional number or null`

                        Maximum number of times the tool can be used in the API request.

                        minimum: 1

                      - `strict: optional boolean`

                        When true, guarantees schema validation on tool names and inputs

                      - `user_location: optional BetaUserLocation or null`

                        Parameters for the user's location. Used to provide more relevant search results.

                        - `type: "approximate"`

                        - `city: optional string or null`

                          The city of the user.

                          minLength: 1, maxLength: 255

                        - `country: optional string or null`

                          The two letter [ISO country code](https://en.wikipedia.org/wiki/ISO_3166-1_alpha-2) of the user.

                          minLength: 2, maxLength: 2

                        - `region: optional string or null`

                          The region of the user.

                          minLength: 1, maxLength: 255

                        - `timezone: optional string or null`

                          The [IANA timezone](https://nodatime.org/TimeZones) of the user.

                          minLength: 1, maxLength: 255

                    - `BetaWebFetchTool20250910 object`

                      - `type: "web_fetch_20250910"`

                      - `name: "web_fetch"`

                        Name of the tool.

                        This is how the tool will be called by the model and in `tool_use` blocks.

                      - `allowed_callers: optional array of "direct" or "code_execution_20250825" or "code_execution_20260120" or "code_execution_20260521"`

                        - `"direct"`

                        - `"code_execution_20250825"`

                        - `"code_execution_20260120"`

                        - `"code_execution_20260521"`

                      - `allowed_domains: optional array of string or null`

                        List of domains to allow fetching from

                      - `blocked_domains: optional array of string or null`

                        List of domains to block fetching from

                      - `cache_control: optional BetaCacheControlEphemeral or null`

                        Create a cache control breakpoint at this content block.

                      - `citations: optional BetaCitationsConfigParam or null`

                        Citations configuration for fetched documents. Citations are disabled by default.

                        - `enabled: optional boolean`

                      - `defer_loading: optional boolean`

                        If true, tool will not be included in initial system prompt. Only loaded when returned via tool_reference from tool search.

                      - `max_content_tokens: optional number or null`

                        Maximum number of tokens used by including web page text content in the context. The limit is approximate and does not apply to binary content such as PDFs.

                        minimum: 1

                      - `max_uses: optional number or null`

                        Maximum number of times the tool can be used in the API request.

                        minimum: 1

                      - `strict: optional boolean`

                        When true, guarantees schema validation on tool names and inputs

                      - `url_sources: optional BetaWebFetchURLSources or null`

                        Which sources contribute to the set of URLs the tool may fetch. Omitted means every source.

                        - `client_tool_results: optional BetaWebFetchURLSourceAll or BetaWebFetchURLSourceNone or BetaWebFetchURLSourceOnly or BetaWebFetchURLSourceExcept`

                          Which client tools' results contribute fetchable URLs: "all", "none", or an only or except list of client tool names from tools[].

                          - `BetaWebFetchURLSourceAll object`

                            The `url_sources` variant under which a source contributes in
                            full: every result of the tool filter's source, or all user input.

                            - `type: "all"`

                          - `BetaWebFetchURLSourceNone object`

                            The `url_sources` variant under which a source contributes nothing:
                            no result of the tool filter's source, or no user input.

                            - `type: "none"`

                          - `BetaWebFetchURLSourceOnly object`

                            The tool filter variant under which only the named tools' results
                            contribute.

                            - `type: "only"`

                            - `tools: array of BetaWebFetchURLSourceToolReference`

                              - `type: "tool_reference"`

                              - `name: string`

                          - `BetaWebFetchURLSourceExcept object`

                            The tool filter variant under which every result but the named
                            tools' contributes.

                            - `type: "except"`

                            - `tools: array of BetaWebFetchURLSourceToolReference`

                              - `type: "tool_reference"`

                              - `name: string`

                        - `server_tool_results: optional BetaWebFetchURLSourceAll or BetaWebFetchURLSourceNone or BetaWebFetchURLSourceOnly or BetaWebFetchURLSourceExcept`

                          Which server tools' results contribute fetchable URLs: "all", "none", or an only or except list of server tool names from tools[]; only web_search and web_fetch results ever contribute.

                          - `BetaWebFetchURLSourceAll object`

                            The `url_sources` variant under which a source contributes in
                            full: every result of the tool filter's source, or all user input.

                          - `BetaWebFetchURLSourceNone object`

                            The `url_sources` variant under which a source contributes nothing:
                            no result of the tool filter's source, or no user input.

                          - `BetaWebFetchURLSourceOnly object`

                            The tool filter variant under which only the named tools' results
                            contribute.

                          - `BetaWebFetchURLSourceExcept object`

                            The tool filter variant under which every result but the named
                            tools' contributes.

                        - `user_input: optional BetaWebFetchURLSourceAll or BetaWebFetchURLSourceNone`

                          Whether URLs in user messages are fetchable: "all" or "none".

                          - `BetaWebFetchURLSourceAll object`

                            The `url_sources` variant under which a source contributes in
                            full: every result of the tool filter's source, or all user input.

                          - `BetaWebFetchURLSourceNone object`

                            The `url_sources` variant under which a source contributes nothing:
                            no result of the tool filter's source, or no user input.

                    - `BetaWebSearchTool20260209 object`

                      - `type: "web_search_20260209"`

                      - `name: "web_search"`

                        Name of the tool.

                        This is how the tool will be called by the model and in `tool_use` blocks.

                      - `allowed_callers: optional array of "direct" or "code_execution_20250825" or "code_execution_20260120" or "code_execution_20260521"`

                        - `"direct"`

                        - `"code_execution_20250825"`

                        - `"code_execution_20260120"`

                        - `"code_execution_20260521"`

                      - `allowed_domains: optional array of string or null`

                        If provided, only these domains will be included in results. Cannot be used alongside `blocked_domains`.

                      - `blocked_domains: optional array of string or null`

                        If provided, these domains will never appear in results. Cannot be used alongside `allowed_domains`.

                      - `cache_control: optional BetaCacheControlEphemeral or null`

                        Create a cache control breakpoint at this content block.

                      - `defer_loading: optional boolean`

                        If true, tool will not be included in initial system prompt. Only loaded when returned via tool_reference from tool search.

                      - `max_uses: optional number or null`

                        Maximum number of times the tool can be used in the API request.

                        minimum: 1

                      - `strict: optional boolean`

                        When true, guarantees schema validation on tool names and inputs

                      - `user_location: optional BetaUserLocation or null`

                        Parameters for the user's location. Used to provide more relevant search results.

                    - `BetaWebFetchTool20260209 object`

                      - `type: "web_fetch_20260209"`

                      - `name: "web_fetch"`

                        Name of the tool.

                        This is how the tool will be called by the model and in `tool_use` blocks.

                      - `allowed_callers: optional array of "direct" or "code_execution_20250825" or "code_execution_20260120" or "code_execution_20260521"`

                        - `"direct"`

                        - `"code_execution_20250825"`

                        - `"code_execution_20260120"`

                        - `"code_execution_20260521"`

                      - `allowed_domains: optional array of string or null`

                        List of domains to allow fetching from

                      - `blocked_domains: optional array of string or null`

                        List of domains to block fetching from

                      - `cache_control: optional BetaCacheControlEphemeral or null`

                        Create a cache control breakpoint at this content block.

                      - `citations: optional BetaCitationsConfigParam or null`

                        Citations configuration for fetched documents. Citations are disabled by default.

                      - `defer_loading: optional boolean`

                        If true, tool will not be included in initial system prompt. Only loaded when returned via tool_reference from tool search.

                      - `max_content_tokens: optional number or null`

                        Maximum number of tokens used by including web page text content in the context. The limit is approximate and does not apply to binary content such as PDFs.

                        minimum: 1

                      - `max_uses: optional number or null`

                        Maximum number of times the tool can be used in the API request.

                        minimum: 1

                      - `strict: optional boolean`

                        When true, guarantees schema validation on tool names and inputs

                      - `url_sources: optional BetaWebFetchURLSources or null`

                        Which sources contribute to the set of URLs the tool may fetch. Omitted means every source.

                    - `BetaWebFetchTool20260309 object`

                      Web fetch tool with use_cache parameter for bypassing cached content.

                      - `type: "web_fetch_20260309"`

                      - `name: "web_fetch"`

                        Name of the tool.

                        This is how the tool will be called by the model and in `tool_use` blocks.

                      - `allowed_callers: optional array of "direct" or "code_execution_20250825" or "code_execution_20260120" or "code_execution_20260521"`

                        - `"direct"`

                        - `"code_execution_20250825"`

                        - `"code_execution_20260120"`

                        - `"code_execution_20260521"`

                      - `allowed_domains: optional array of string or null`

                        List of domains to allow fetching from

                      - `blocked_domains: optional array of string or null`

                        List of domains to block fetching from

                      - `cache_control: optional BetaCacheControlEphemeral or null`

                        Create a cache control breakpoint at this content block.

                      - `citations: optional BetaCitationsConfigParam or null`

                        Citations configuration for fetched documents. Citations are disabled by default.

                      - `defer_loading: optional boolean`

                        If true, tool will not be included in initial system prompt. Only loaded when returned via tool_reference from tool search.

                      - `max_content_tokens: optional number or null`

                        Maximum number of tokens used by including web page text content in the context. The limit is approximate and does not apply to binary content such as PDFs.

                        minimum: 1

                      - `max_uses: optional number or null`

                        Maximum number of times the tool can be used in the API request.

                        minimum: 1

                      - `strict: optional boolean`

                        When true, guarantees schema validation on tool names and inputs

                      - `url_sources: optional BetaWebFetchURLSources or null`

                        Which sources contribute to the set of URLs the tool may fetch. Omitted means every source.

                      - `use_cache: optional boolean`

                        Whether to use cached content. Set to false to bypass the cache and fetch fresh content. Only set to false when the user explicitly requests fresh content or when fetching rapidly-changing sources.

                    - `BetaWebSearchTool20260318 object`

                      - `type: "web_search_20260318"`

                      - `name: "web_search"`

                        Name of the tool.

                        This is how the tool will be called by the model and in `tool_use` blocks.

                      - `allowed_callers: optional array of "direct" or "code_execution_20250825" or "code_execution_20260120" or "code_execution_20260521"`

                        - `"direct"`

                        - `"code_execution_20250825"`

                        - `"code_execution_20260120"`

                        - `"code_execution_20260521"`

                      - `allowed_domains: optional array of string or null`

                        If provided, only these domains will be included in results. Cannot be used alongside `blocked_domains`.

                      - `blocked_domains: optional array of string or null`

                        If provided, these domains will never appear in results. Cannot be used alongside `allowed_domains`.

                      - `cache_control: optional BetaCacheControlEphemeral or null`

                        Create a cache control breakpoint at this content block.

                      - `defer_loading: optional boolean`

                        If true, tool will not be included in initial system prompt. Only loaded when returned via tool_reference from tool search.

                      - `max_uses: optional number or null`

                        Maximum number of times the tool can be used in the API request.

                        minimum: 1

                      - `response_inclusion: optional "full" or "excluded"`

                        How this tool's result blocks appear in the API response when the result was consumed by a completed code_execution call in the same turn. 'full' returns the complete content (default). 'excluded' drops the nested server_tool_use and result block pair entirely. Results from direct calls, or from code_execution calls that paused before completing, are always returned in full so they can be sent back on the next turn.

                        - `"full"`

                        - `"excluded"`

                      - `strict: optional boolean`

                        When true, guarantees schema validation on tool names and inputs

                      - `user_location: optional BetaUserLocation or null`

                        Parameters for the user's location. Used to provide more relevant search results.

                    - `BetaWebFetchTool20260318 object`

                      - `type: "web_fetch_20260318"`

                      - `name: "web_fetch"`

                        Name of the tool.

                        This is how the tool will be called by the model and in `tool_use` blocks.

                      - `allowed_callers: optional array of "direct" or "code_execution_20250825" or "code_execution_20260120" or "code_execution_20260521"`

                        - `"direct"`

                        - `"code_execution_20250825"`

                        - `"code_execution_20260120"`

                        - `"code_execution_20260521"`

                      - `allowed_domains: optional array of string or null`

                        List of domains to allow fetching from

                      - `blocked_domains: optional array of string or null`

                        List of domains to block fetching from

                      - `cache_control: optional BetaCacheControlEphemeral or null`

                        Create a cache control breakpoint at this content block.

                      - `citations: optional BetaCitationsConfigParam or null`

                        Citations configuration for fetched documents. Citations are disabled by default.

                      - `defer_loading: optional boolean`

                        If true, tool will not be included in initial system prompt. Only loaded when returned via tool_reference from tool search.

                      - `max_content_tokens: optional number or null`

                        Maximum number of tokens used by including web page text content in the context. The limit is approximate and does not apply to binary content such as PDFs.

                        minimum: 1

                      - `max_uses: optional number or null`

                        Maximum number of times the tool can be used in the API request.

                        minimum: 1

                      - `response_inclusion: optional "full" or "excluded"`

                        How this tool's result blocks appear in the API response when the result was consumed by a completed code_execution call in the same turn. 'full' returns the complete content (default). 'excluded' drops the nested server_tool_use and result block pair entirely. Results from direct calls, or from code_execution calls that paused before completing, are always returned in full so they can be sent back on the next turn.

                        - `"full"`

                        - `"excluded"`

                      - `strict: optional boolean`

                        When true, guarantees schema validation on tool names and inputs

                      - `url_sources: optional BetaWebFetchURLSources or null`

                        Which sources contribute to the set of URLs the tool may fetch. Omitted means every source.

                      - `use_cache: optional boolean`

                        Whether to use cached content. Set to false to bypass the cache and fetch fresh content. Only set to false when the user explicitly requests fresh content or when fetching rapidly-changing sources.

                    - `BetaAdvisorTool20260301 object`

                      - `type: "advisor_20260301"`

                      - `model: Model`

                        The model that will complete your prompt.

                        See [models](https://docs.anthropic.com/en/docs/models-overview) for additional details and options.

                        - `"claude-opus-5-6"`

                          Powerful intelligence for coding, knowledge work, and long-running agents

                        - `"claude-sonnet-5-6"`

                          Efficient model for coding and agents

                        - `"claude-fable-5-2"`

                          Built for the most ambitious work in coding, enterprise workflows, and the sciences

                        - `"claude-mythos-5-2"`

                          Built for the most demanding cybersecurity and life sciences research, available through verification programs

                        - `"claude-haiku-5-5"`

                          Fastest model for high-volume, real-time tasks

                        - `"claude-sonnet-5-5"`

                          Efficient model for coding and agents

                        - `"claude-fable-5-1"`

                          Frontier intelligence for ambitious tasks across coding, scientific discovery, and enterprise workflows

                        - `"claude-opus-5-5"`

                          Powerful intelligence for coding, knowledge work, and long-running agents

                        - `"claude-mythos-5-1"`

                          Our most capable model for cybersecurity and biology research, available through trusted access programs

                        - `"claude-sonnet-5"`

                          Efficient model for coding and agents

                        - `"claude-fable-5"`

                          Next generation of intelligence for the hardest knowledge work and coding problems

                        - `"claude-mythos-5"`

                          Most capable model for cybersecurity and biology research

                        - `"claude-opus-5"`

                          Powerful intelligence for long-running agents and coding

                        - `"claude-opus-4-8"`

                          Powerful intelligence for long-running agents and coding

                        - `"claude-opus-4-7"`

                          Powerful intelligence for long-running agents and coding

                        - `"claude-opus-4-6"`

                          Powerful intelligence for long-running agents and coding

                        - `"claude-sonnet-4-6"`

                          Best combination of speed and intelligence

                        - `"claude-haiku-4-5"`

                        - `"claude-haiku-4-5-20251001"`

                        - `"claude-opus-4-5"`

                          **Deprecated**: Will reach end-of-life on January 22, 2027. Please migrate to claude-opus-5-5. Visit https://docs.anthropic.com/en/docs/resources/model-deprecations for more information.

                          Powerful intelligence for long-running agents and coding

                        - `"claude-opus-4-5-20251101"`

                          **Deprecated**: Will reach end-of-life on January 22, 2027. Please migrate to claude-opus-5-5. Visit https://docs.anthropic.com/en/docs/resources/model-deprecations for more information.

                          Powerful intelligence for long-running agents and coding

                        - `string`

                      - `name: "advisor"`

                        Name of the tool.

                        This is how the tool will be called by the model and in `tool_use` blocks.

                      - `allowed_callers: optional array of "direct" or "code_execution_20250825" or "code_execution_20260120" or "code_execution_20260521"`

                        - `"direct"`

                        - `"code_execution_20250825"`

                        - `"code_execution_20260120"`

                        - `"code_execution_20260521"`

                      - `cache_control: optional BetaCacheControlEphemeral or null`

                        Create a cache control breakpoint at this content block.

                      - `caching: optional BetaCacheControlEphemeral or null`

                        Caching for the advisor's own prompt. When set, each advisor call writes a cache entry at the given TTL so subsequent calls in the same conversation read the stable prefix. When omitted, the advisor prompt is not cached.

                      - `defer_loading: optional boolean`

                        If true, tool will not be included in initial system prompt. Only loaded when returned via tool_reference from tool search.

                      - `max_tokens: optional number or null`

                        Bounds the advisor's total output (thinking + text) per call. When the advisor hits this cap, the returned advisor_result or advisor_redacted_result block carries stop_reason='max_tokens', and a truncation note is appended to the advice text the worker model sees (inside the encrypted blob in redacted mode). When set, the API also passes the advisor its remaining-token budget, so the advisor shapes its output toward the cap. When omitted, the advisor model's default output cap applies and the API doesn't pass a budget.

                        minimum: 1024

                      - `max_uses: optional number or null`

                        Maximum number of times the tool can be used in the API request.

                        minimum: 1

                      - `strict: optional boolean`

                        When true, guarantees schema validation on tool names and inputs

                    - `BetaToolSearchToolBM25_20251119 object`

                      - `type: "tool_search_tool_bm25_20251119" or "tool_search_tool_bm25"`

                        - `"tool_search_tool_bm25_20251119"`

                        - `"tool_search_tool_bm25"`

                      - `name: "tool_search_tool_bm25"`

                        Name of the tool.

                        This is how the tool will be called by the model and in `tool_use` blocks.

                      - `allowed_callers: optional array of "direct" or "code_execution_20250825" or "code_execution_20260120" or "code_execution_20260521"`

                        - `"direct"`

                        - `"code_execution_20250825"`

                        - `"code_execution_20260120"`

                        - `"code_execution_20260521"`

                      - `cache_control: optional BetaCacheControlEphemeral or null`

                        Create a cache control breakpoint at this content block.

                      - `defer_loading: optional boolean`

                        If true, tool will not be included in initial system prompt. Only loaded when returned via tool_reference from tool search.

                      - `strict: optional boolean`

                        When true, guarantees schema validation on tool names and inputs

                    - `BetaToolSearchToolRegex20251119 object`

                      - `type: "tool_search_tool_regex_20251119" or "tool_search_tool_regex"`

                        - `"tool_search_tool_regex_20251119"`

                        - `"tool_search_tool_regex"`

                      - `name: "tool_search_tool_regex"`

                        Name of the tool.

                        This is how the tool will be called by the model and in `tool_use` blocks.

                      - `allowed_callers: optional array of "direct" or "code_execution_20250825" or "code_execution_20260120" or "code_execution_20260521"`

                        - `"direct"`

                        - `"code_execution_20250825"`

                        - `"code_execution_20260120"`

                        - `"code_execution_20260521"`

                      - `cache_control: optional BetaCacheControlEphemeral or null`

                        Create a cache control breakpoint at this content block.

                      - `defer_loading: optional boolean`

                        If true, tool will not be included in initial system prompt. Only loaded when returned via tool_reference from tool search.

                      - `strict: optional boolean`

                        When true, guarantees schema validation on tool names and inputs

                    - `BetaMCPToolset object`

                      Configuration for a group of tools from an MCP server.

                      Allows configuring enabled status and defer_loading for all tools
                      from an MCP server, with optional per-tool overrides.

                      - `type: "mcp_toolset"`

                      - `mcp_server_name: string`

                        Name of the MCP server to configure tools for

                        minLength: 1, maxLength: 255

                      - `cache_control: optional BetaCacheControlEphemeral or null`

                        Create a cache control breakpoint at this content block.

                      - `configs: optional map[BetaMCPToolConfig] or null`

                        Configuration overrides for specific tools, keyed by tool name

                        - `defer_loading: optional boolean`

                        - `enabled: optional boolean`

                      - `default_config: optional BetaMCPToolDefaultConfig`

                        Default configuration applied to all tools from this server

                        - `defer_loading: optional boolean`

                        - `enabled: optional boolean`

                      - `tools: optional array of BetaMCPToolParam or null`

                        The server's tool listing, pinned: when present, the server is not asked for its tools before sampling and exactly these entries, with `default_config` and `configs` applied, are the toolset's tools. Copy it from the `mcp_tool_listing` block of an earlier response.

                        - `input_schema: map[unknown]`

                          The tool's input schema as the MCP server lists it, verbatim.

                        - `name: string`

                          The tool's name as the MCP server lists it (not prefixed with the server name).

                          minLength: 1

                        - `description: optional string or null`

                          The tool's description as the MCP server lists it.

                    - `BetaWaitTool20261101 object`

                      The tool that the model calls when it has nothing to do until a running
                      tool call has a result.

                      Declare it from the first request of a conversation, so that `tools` does not
                      change midway. A request must declare it once `messages` holds a `tool_result`
                      whose `status` is `running`, or a later result for the same call.

                      The API does not wait. After a `wait` call, send your next request when a
                      result is ready, or when any `timeout_seconds` in the `wait` call's input or
                      your `max_wait_seconds` has passed. In that request, answer the `wait` call
                      with a `tool_result` of its own, and send each ready result as a `tool_result`
                      with the `tool_use_id` of the call that it belongs to.

                      - `type: "wait_20261101"`

                      - `name: "wait"`

                        Name of the tool.

                        This is how the tool will be called by the model and in `tool_use` blocks.

                      - `cache_control: optional BetaCacheControlEphemeral or null`

                        Create a cache control breakpoint at this content block.

                      - `max_wait_seconds: optional number`

                        The longest that one wait may last, in seconds. The model is told this limit. The API does not enforce it, so your code must end the wait.

                        minimum: 1, maximum: 86400

            - `BetaResponseToolRemovalBlock object`

              An entry of a `compaction` block's `tool_changes`: a tool of the
              request's `tools` (or an MCP tool or toolset) that the compacted range
              withdrew. Send it back unchanged.

              - `type: "tool_removal"`

                default: tool_removal

              - `tool: BetaResponseToolChangeToolReference or BetaResponseToolChangeMCPToolReference or BetaResponseToolChangeMCPToolsetReference`

                A reference to the withdrawn `tools` entry, MCP tool or MCP toolset.

                - `BetaResponseToolChangeToolReference object`

                  Reference to a single tool, by the name the model uses to call it, as
                  a `compaction` block's `tool_changes` entry reports it: a tool
                  declared in `tools` or defined by an earlier `tool_addition` block.
                  Send it back unchanged with the block.

                - `BetaResponseToolChangeMCPToolReference object`

                  Reference to a single MCP tool, by its server and its name on that
                  server, as a `compaction` block's `tool_changes` entry reports it.
                  Send it back unchanged with the block.

                - `BetaResponseToolChangeMCPToolsetReference object`

                  Reference to every tool in the named MCP server's toolset, as a
                  `compaction` block's `tool_changes` entry reports it. Send it back
                  unchanged with the block.

        - `BetaFallbackBlock object`

          Marks the point in `content` where one model's output gives way to the next.

          One block appears per hop where a preceding model actually ran this turn and
          declined. A turn where no preceding model ran and declined has no such
          boundary and carries no block — the signal for whether a fallback model
          served the response is the presence of a `fallback_message` entry in
          `usage.iterations`, not this block.

          The block is treated like a server-tool content block for streaming: it
          arrives via the standard `content_block_start` / `content_block_stop`
          pair and carries no deltas.

          - `type: "fallback"`

            default: fallback

          - `from: BetaFallbackInfo`

            The model whose output ends at this point — the model that declined at this hop. When the declining hop is the requested model, its `model` echoes the top-level `model` string the caller sent (alias or canonical); when the declining hop is a fallback model, its `model` is that model's canonical id.

            - `model: Model`

              The model that will complete your prompt.

              See [models](https://docs.anthropic.com/en/docs/models-overview) for additional details and options.

          - `to: BetaFallbackInfo`

            The fallback model producing the content that follows this block. Its `model` is always the canonical id.

          - `trigger: BetaFallbackRefusalTrigger`

            What caused the `from` model to hand over at this hop.

            - `type: "refusal"`

              default: refusal

            - `category: "cyber" or "bio" or "frontier_llm" or 3 more or null`

              The policy category that triggered the `from` model's refusal at this hop. `null` when the refusal doesn't map to a named category. Same vocabulary as `stop_details.category`.

              - `"cyber"`

                The request could enable cyber harm, such as malware or exploit development. Benign cybersecurity work can also trigger this category.

              - `"bio"`

                The request could enable biological harm, such as dangerous lab methods. Beneficial life sciences work can also trigger this category.

              - `"frontier_llm"`

                The request may involve work that could speed up frontier AI development. Adjacent AI research work can also trigger this category.

              - `"reasoning_extraction"`

                The request asks the model to reproduce its internal reasoning in the response text. To get reasoning in a structured form instead, use [adaptive thinking](https://platform.claude.com/docs/en/build-with-claude/adaptive-thinking?sdk=http).

              - `"general_harms"`

                The request could be related to an area that was determined as harmful. Benign work might sometimes trigger this category.

              - `"cryptanalysis"`

                The request could help with research aimed at breaking widely used cryptography deployed in real-world systems, including legacy or deprecated schemes, or at solving the math problems that this cryptography relies on. Benign math and cybersecurity work can also trigger this category.

        - `BetaMCPToolListingBlock object`

          The tool listing the server fetched from an MCP server while producing
          this response. Send the assistant message back unchanged, this block
          included, so later requests use this listing instead of asking the MCP
          server again.

          - `type: "mcp_tool_listing"`

            default: mcp_tool_listing

          - `mcp_server_name: string`

          - `tools: array of BetaMCPTool`

            - `input_schema: map[unknown]`

            - `name: string`

            - `description: optional string`

      - `context_management: BetaContextManagementResponse or null`

        Context management response.

        Information about context management strategies applied during the request.

        - `applied_edits: array of BetaClearToolUses20250919EditResponse or BetaClearThinking20251015EditResponse`

          List of context management edits that were applied.

          - `BetaClearToolUses20250919EditResponse object`

            - `type: "clear_tool_uses_20250919"`

              The type of context management edit applied.

              default: clear_tool_uses_20250919

            - `cleared_input_tokens: number`

              Number of input tokens cleared by this edit.

              minimum: 0

            - `cleared_tool_uses: number`

              Number of tool uses that were cleared.

              minimum: 0

          - `BetaClearThinking20251015EditResponse object`

            - `type: "clear_thinking_20251015"`

              The type of context management edit applied.

              default: clear_thinking_20251015

            - `cleared_input_tokens: number`

              Number of input tokens cleared by this edit.

              minimum: 0

            - `cleared_thinking_turns: number`

              Number of thinking turns that were cleared.

              minimum: 0

      - `diagnostics: BetaDiagnostics or null`

        Request-level diagnostics. `null` when the request did not supply `diagnostics`, or when it did and no prompt-cache divergence was detected.

        - `cache_miss_reason: BetaCacheMissReason or null`

          Explains why the prompt cache could not fully reuse the prefix from the request identified by `diagnostics.previous_message_id`. `null` means diagnosis is still pending — the response was serialized before the background comparison completed.

          - `BetaCacheMissModelChanged object`

            A `cache_miss_reason` for a request whose `model` or `speed` differs from the previous request's.

            See the [cache diagnostics guide](https://platform.claude.com/docs/en/build-with-claude/cache-diagnostics?sdk=http#cache-miss-reason-types) to learn what to change for each reason.

            - `type: "model_changed"`

              default: model_changed

            - `cache_missed_input_tokens: number`

              Approximate number of input tokens that would have been read from cache had the prefix matched the previous request.

          - `BetaCacheMissSystemChanged object`

            A `cache_miss_reason` for a request whose `system` differs from the previous request's.

            See the [cache diagnostics guide](https://platform.claude.com/docs/en/build-with-claude/cache-diagnostics?sdk=http#cache-miss-reason-types) to learn what to change for each reason.

            - `type: "system_changed"`

              default: system_changed

            - `cache_missed_input_tokens: number`

              Approximate number of input tokens that would have been read from cache had the prefix matched the previous request.

          - `BetaCacheMissToolsChanged object`

            A `cache_miss_reason` for a request whose `tools` differ from the previous request's, for example because tools were added, removed, or reordered.

            See the [cache diagnostics guide](https://platform.claude.com/docs/en/build-with-claude/cache-diagnostics?sdk=http#cache-miss-reason-types) to learn what to change for each reason.

            - `type: "tools_changed"`

              default: tools_changed

            - `cache_missed_input_tokens: number`

              Approximate number of input tokens that would have been read from cache had the prefix matched the previous request.

          - `BetaCacheMissMessagesChanged object`

            A `cache_miss_reason` for a request whose `messages` differ from the previous request's in an earlier entry, instead of only having entries appended. The `model`, `system`, and `tools` match.

            See the [cache diagnostics guide](https://platform.claude.com/docs/en/build-with-claude/cache-diagnostics?sdk=http#cache-miss-reason-types) to learn what to change for each reason.

            - `type: "messages_changed"`

              default: messages_changed

            - `cache_missed_input_tokens: number`

              Approximate number of input tokens that would have been read from cache had the prefix matched the previous request.

          - `BetaCacheMissPreviousMessageNotFound object`

            A `cache_miss_reason` for when the API doesn't have a stored record of the request that `diagnostics.previous_message_id` references.

            This doesn't mean that this request changed.

            See the [cache diagnostics guide](https://platform.claude.com/docs/en/build-with-claude/cache-diagnostics?sdk=http#cache-miss-reason-types) to learn what to change for each reason.

            - `type: "previous_message_not_found"`

              default: previous_message_not_found

          - `BetaCacheMissUnavailable object`

            A `cache_miss_reason` for when the API can't give a diagnosis. The request itself was processed normally.

            This includes a request whose `model`, `system`, and `tools` match the previous request's but whose other prompt-affecting parameters, such as `thinking` or `tool_choice`, differ.

            See the [cache diagnostics guide](https://platform.claude.com/docs/en/build-with-claude/cache-diagnostics?sdk=http#cache-miss-reason-types) to learn what to change for each reason.

            - `type: "unavailable"`

              default: unavailable

      - `model: Model`

        The model that will complete your prompt.

        See [models](https://docs.anthropic.com/en/docs/models-overview) for additional details and options.

      - `role: "assistant"`

        Conversational role of the generated message.

        This will always be `"assistant"`.

        default: assistant

      - `stop_details: BetaStopDetails or null`

        Structured information about why model output stopped.

        This is `null` when the `stop_reason` has no additional detail to report.

        - `BetaRefusalStopDetails object`

          Structured information about a refusal.

          - `type: "refusal"`

            default: refusal

          - `category: "cyber" or "bio" or "frontier_llm" or 3 more or null`

            The policy category that triggered the refusal.

            `null` when the refusal doesn't map to a named category.

            - `"cyber"`

              The request could enable cyber harm, such as malware or exploit development. Benign cybersecurity work can also trigger this category.

            - `"bio"`

              The request could enable biological harm, such as dangerous lab methods. Beneficial life sciences work can also trigger this category.

            - `"frontier_llm"`

              The request may involve work that could speed up frontier AI development. Adjacent AI research work can also trigger this category.

            - `"reasoning_extraction"`

              The request asks the model to reproduce its internal reasoning in the response text. To get reasoning in a structured form instead, use [adaptive thinking](https://platform.claude.com/docs/en/build-with-claude/adaptive-thinking?sdk=http).

            - `"general_harms"`

              The request could be related to an area that was determined as harmful. Benign work might sometimes trigger this category.

            - `"cryptanalysis"`

              The request could help with research aimed at breaking widely used cryptography deployed in real-world systems, including legacy or deprecated schemes, or at solving the math problems that this cryptography relies on. Benign math and cybersecurity work can also trigger this category.

          - `explanation: string or null`

            Human-readable explanation of the refusal.

            This text is not guaranteed to be stable. `null` when no explanation is available for the category.

          - `fallback_credit_token: string or null`

            Opaque code that refunds the cache-miss cost when retrying this refused
            request on the fallback model. Pass it as `fallback_credit_token` on the
            retry request. Expires 5 minutes after the refusal.

            The retry is sent either with the same request body (`system`, `messages`,
            `tools`, and other render-shaping fields), or with the same body plus one
            appended `assistant` message whose content is the partial text (with any
            trailing whitespace stripped from the final text block) and paired
            server-tool blocks from this refusal — which also authorizes that
            appended turn as an assistant-prefill continuation on models that otherwise
            disallow prefill. A token minted mid-server-tool-loop whose partial content
            was continuable may only be redeemed the second way — if a same-body retry
            is rejected with a 400 saying the token must be redeemed by continuing the
            partial response, retry the second way instead. Either way: same workspace,
            same platform; a mismatch is a 400. Resending a token for an already-warm
            prefix is permitted but yields no additional credit.

            `null` when the refused model isn't eligible for a fallback credit.

          - `fallback_has_prefill_claim: boolean or null`

            Whether the accompanying `fallback_credit_token` may be redeemed with the
            appended-assistant retry form. Only set when `fallback_credit_token` is
            present.

            `true`: retry by resending the same request body plus one appended
            `assistant` message whose content is this response's `content` with any
            trailing whitespace stripped from the final text block and unpaired
            `tool_use` blocks omitted (the same appended-turn shape described on
            `fallback_credit_token`), with the token attached. `false`: retry by
            resending the original request body unchanged, with the token attached —
            the appended-assistant form is not available for this refusal (no
            continuable partial content, or the request uses `output_format` or a
            `tool_choice` that forces tool use). One exception: when the request used
            `output_format` or a forced `tool_choice` and the refusal arrived after
            server tools (including MCP connector tools) had already executed, the
            token may not be redeemable by either retry form; if the exact-body retry
            is then rejected with a 400 saying the token must be redeemed by
            continuing the partial response, discard the token and retry without it.

            Advisory: if an appended-assistant retry is rejected with a 400 despite
            `true`, fall back to resending the original request body with the token.

          - `recommended_model: string or null`

            The server's suggested retry target for this refusal. Populated when a fallback attempt could not be made (the fallback model's rate limit was exhausted, or it was overloaded); names the fallback model the caller can retry directly. Null otherwise.

          - `resumption: BetaRefusalStopDetailsResumption or null`

            Whether another model can take over the turn with a token. `null` when the request does not enable `resumption`. When it is set, `fallback_credit_token` and `fallback_has_prefill_claim` are `null`.

            - `BetaResumptionAvailableOnOtherModel object`

              This refusal has a token for another model.

              - `type: "available_on_other_model"`

                default: available_on_other_model

              - `token: string`

                Opaque token that lets another model take over the turn. Send the request again with `model` set to a permitted fallback target of the model that refused, without `fallbacks`, and with `resumption` set to `{"type": "enabled", "token": "..."}`, using this value as the token. To continue the turn, end `messages` in all of the complete blocks of the turn. To start again, send none of them. The token expires 5 minutes after the refusal.

            - `BetaResumptionUnavailable object`

              This stop has no token.

              - `type: "unavailable"`

                default: unavailable

        - `BetaPauseStopDetails object`

          The server paused the turn. The caller continues it by sending the request again with the response's content at the end of `messages` in an `assistant` message. That request also sends the token, or disables `resumption`.

          - `type: "pause_turn"`

            default: pause_turn

          - `resumption: BetaStopDetailsResumption`

            Whether this stop has a token.

            - `BetaResumptionAvailable object`

              This stop has a token.

              - `type: "available"`

                default: available

              - `token: string`

                Opaque token that continues the turn. Send the request again with the response's content at the end of `messages` in an `assistant` message, and `resumption` set to `{"type": "enabled", "token": "..."}`, using this value as the token.

                Store the token and send it back unchanged, within 24 hours. It can be far larger than the rest of the response, and its size and encoding can change.

            - `BetaResumptionUnavailable object`

              This stop has no token.

        - `BetaMaxTokensStopDetails object`

          The response reached `max_tokens`.

          - `type: "max_tokens"`

            default: max_tokens

          - `resumption: BetaStopDetailsResumption`

            Whether this stop has a token.

        - `BetaServerTimeoutStopDetails object`

          The response reached the server timeout.

          - `type: "server_timeout"`

            default: server_timeout

          - `resumption: BetaStopDetailsResumption`

            Whether this stop has a token.

        - `BetaEndTurnStopDetails object`

          The model reached a natural stopping point.

          - `type: "end_turn"`

            default: end_turn

        - `BetaToolUseStopDetails object`

          The model called one or more tools.

          - `type: "tool_use"`

            default: tool_use

        - `BetaStopSequenceStopDetails object`

          The model wrote a stop sequence.

          - `type: "stop_sequence"`

            default: stop_sequence

        - `BetaCompactionStopDetails object`

          The server compacted the conversation.

          - `type: "compaction"`

            default: compaction

        - `BetaModelContextWindowExceededStopDetails object`

          The turn filled the model's context window.

          - `type: "model_context_window_exceeded"`

            default: model_context_window_exceeded

        - `BetaSchemaEnforcementFailedStopDetails object`

          The model's output didn't match your schema.

          - `type: "schema_enforcement_failed"`

            default: schema_enforcement_failed

      - `stop_reason: BetaStopReason or null`

        The reason the response stopped.

        Possible values:

        * `"end_turn"`: The model reached a natural stopping point.
        * `"max_tokens"`: The response reached your `max_tokens` limit or the model's maximum.
        * `"stop_sequence"`: The model generated one of your `stop_sequences`.
        * `"tool_use"`: The model called one or more tools.
        * `"pause_turn"`: The API paused a long-running turn. To continue, send the response back as-is in another request.
        * `"refusal"`: Streaming classifiers intervened to handle a possible policy violation.
        * `"model_context_window_exceeded"`: The model reached its context window limit.
        * `"schema_enforcement_failed"`: The model's output didn't match the schema of your output format or strict tool. Discard the response, and don't run its tool calls.

        This value is null only in the `message_start` event of a streaming response.

        - `"end_turn"`

        - `"max_tokens"`

        - `"stop_sequence"`

        - `"tool_use"`

        - `"pause_turn"`

        - `"server_timeout"`

        - `"compaction"`

        - `"refusal"`

        - `"model_context_window_exceeded"`

        - `"schema_enforcement_failed"`

      - `stop_sequence: string or null`

        Which custom stop sequence was generated, if any.

        This value will be a non-null string if one of your custom stop sequences was generated.

      - `usage: BetaUsage`

        Billing and rate-limit usage.

        Anthropic's API bills and rate-limits by token counts, as tokens represent the underlying cost to our systems.

        Under the hood, the API transforms requests into a format suitable for the model. The model's output then goes through a parsing stage before becoming an API response. As a result, the token counts in `usage` will not match one-to-one with the exact visible content of an API request or response.

        For example, `output_tokens` will be non-zero, even for an empty string response from Claude.

        Total input tokens in a request is the summation of `input_tokens`, `cache_creation_input_tokens`, and `cache_read_input_tokens`.

        - `cache_creation: BetaCacheCreation or null`

          Breakdown of cached tokens by TTL

          - `ephemeral_1h_input_tokens: number`

            The number of input tokens used to create the 1 hour cache entry.

            default: 0, minimum: 0

          - `ephemeral_5m_input_tokens: number`

            The number of input tokens used to create the 5 minute cache entry.

            default: 0, minimum: 0

        - `cache_creation_input_tokens: number or null`

          The number of input tokens used to create the cache entry.

          minimum: 0

        - `cache_read_input_tokens: number or null`

          The number of input tokens read from the cache.

          minimum: 0

        - `fallback_credit: BetaFallbackCreditUsage or null`

          Outcome of the `fallback_credit_token` presented on this request.

          Present on every response to a non-batch request that carried a
          `fallback_credit_token`, in either redemption mode; absent otherwise (batch
          items accept and ignore the token and carry no outcome object).

          - `status: BetaFallbackCreditRedeemed or BetaFallbackCreditNotApplied`

            Whether the fallback-credit reprice was applied to this response's billing.

            A union discriminated on `type`. `redeemed`: the retry is billed as if
            the conversation had been on the retry model all along — including when the
            resulting shift is zero because there was nothing to move. `not_applied`:
            no reprice was applied; the arm's `reason` says why.

            - `BetaFallbackCreditRedeemed object`

              The reprice was applied: the retry is billed as if the conversation
              had been on the retry model all along.

              - `type: "redeemed"`

                default: redeemed

            - `BetaFallbackCreditNotApplied object`

              No reprice was applied; `reason` says why.

              - `type: "not_applied"`

                default: not_applied

              - `reason: "body_mismatch" or "continuation_excluded" or "continuation_only" or 9 more`

                Why the reprice was not applied.

                A closed enum; additions to the redemption-check vocabulary arrive as
                deliberate schema updates.

                - `"body_mismatch"`

                - `"continuation_excluded"`

                - `"continuation_only"`

                - `"expired"`

                - `"invalid_target_model"`

                - `"not_enabled"`

                - `"reprice_unavailable"`

                - `"temporarily_unavailable"`

                - `"variant_fields_present"`

                - `"wrong_organization"`

                - `"wrong_platform"`

                - `"wrong_workspace"`

              - `remove_to_redeem: optional array of string or null`

                Request fields to remove before retrying, so the retry can redeem this
                token.

                Present exactly when `reason` is `variant_fields_present` — never null,
                never an empty array; absent otherwise. Fields are named only from your own request, and only after
                the sealed variant hash matched. A served best-effort retry has already
                been billed at normal price; nothing redeems retroactively, but a corrected
                re-send inside the token's five-minute window can still redeem.

        - `inference_geo: string or null`

          The geographic region where inference was performed for this request.

        - `input_tokens: number`

          The number of input tokens which were used.

          minimum: 0

        - `iterations: BetaIterationsUsage or null`

          Per-iteration token usage breakdown.

          Each entry represents one sampling iteration, with its own input/output token counts and cache statistics, discriminated by `type`. For `message` entries (model sampling iterations, such as the turns of a server-side tool use loop), this allows you to:

          - Calculate the context window size from the last `message` entry
          - Understand token accumulation across server-side tool use loops

          A `compaction` entry reports the token usage of the compaction operation itself — the server-side request that summarizes the context being closed — NOT the size of the context that was compacted away, and its token counts can be much smaller than that closed context (for example, a compaction that closes a ~200k-token context can report only a few thousand tokens). Do not derive the context window size from a `compaction` entry, even when it is the last entry. A `compaction` entry's tokens are not included in the top-level `usage` fields. When an input-token trigger is in effect (the default — 150,000 tokens unless configured otherwise), each `compaction` entry closes a context that had reached at least that threshold, though the context can exceed it by the final iteration's output and tool results.

          - `BetaMessageIterationUsage object`

            Token usage for a sampling iteration.

            - `type: "message"`

              Usage for a sampling iteration

              default: message

            - `cache_creation: BetaCacheCreation or null`

              Breakdown of cached tokens by TTL

            - `cache_creation_input_tokens: number`

              The number of input tokens used to create the cache entry.

              default: 0, minimum: 0

            - `cache_read_input_tokens: number`

              The number of input tokens read from the cache.

              default: 0, minimum: 0

            - `input_tokens: number`

              The number of input tokens which were used.

              minimum: 0

            - `model: Model or null`

              The model that will complete your prompt.

              See [models](https://docs.anthropic.com/en/docs/models-overview) for additional details and options.

            - `output_tokens: number`

              The number of output tokens which were used.

              minimum: 0

          - `BetaCompactionIterationUsage object`

            Token usage for a compaction iteration.

            - `type: "compaction"`

              Usage for a compaction iteration

              default: compaction

            - `cache_creation: BetaCacheCreation or null`

              Breakdown of cached tokens by TTL

            - `cache_creation_input_tokens: number`

              The number of input tokens used to create the cache entry.

              default: 0, minimum: 0

            - `cache_read_input_tokens: number`

              The number of input tokens read from the cache.

              default: 0, minimum: 0

            - `input_tokens: number`

              The number of input tokens which were used.

              minimum: 0

            - `output_tokens: number`

              The number of output tokens which were used.

              minimum: 0

          - `BetaAdvisorMessageIterationUsage object`

            Token usage for an advisor sub-inference iteration.

            - `type: "advisor_message"`

              Usage for an advisor sub-inference iteration

              default: advisor_message

            - `cache_creation: BetaCacheCreation or null`

              Breakdown of cached tokens by TTL

            - `cache_creation_input_tokens: number`

              The number of input tokens used to create the cache entry.

              default: 0, minimum: 0

            - `cache_read_input_tokens: number`

              The number of input tokens read from the cache.

              default: 0, minimum: 0

            - `input_tokens: number`

              The number of input tokens which were used.

              minimum: 0

            - `model: Model`

              The model that will complete your prompt.

              See [models](https://docs.anthropic.com/en/docs/models-overview) for additional details and options.

            - `output_tokens: number`

              The number of output tokens which were used.

              minimum: 0

          - `BetaFallbackMessageIterationUsage object`

            Token usage for the fallback-model attempt of a server-side fallback request.

            The terminal entry of a fallback-served turn: when a fallback hop's
            output is the returned message, the entry for the iteration that
            completed it carries this type in place of `message`. A declined hop
            and the serving hop's earlier tool-loop iterations produce `message`
            entries. Whether a fallback model served the response is signalled by
            the presence of this entry in `usage.iterations`.

            - `type: "fallback_message"`

              Usage for the fallback-model attempt that served the response

              default: fallback_message

            - `cache_creation: BetaCacheCreation or null`

              Breakdown of cached tokens by TTL

            - `cache_creation_input_tokens: number`

              The number of input tokens used to create the cache entry.

              default: 0, minimum: 0

            - `cache_read_input_tokens: number`

              The number of input tokens read from the cache.

              default: 0, minimum: 0

            - `input_tokens: number`

              The number of input tokens which were used.

              minimum: 0

            - `model: Model`

              The model that will complete your prompt.

              See [models](https://docs.anthropic.com/en/docs/models-overview) for additional details and options.

            - `output_tokens: number`

              The number of output tokens which were used.

              minimum: 0

        - `output_tokens: number`

          The number of output tokens which were used.

          minimum: 0

        - `output_tokens_details: BetaOutputTokensDetails or null`

          Breakdown of output tokens by category.

          `output_tokens` remains the inclusive, authoritative total used for billing.
          This object provides a read-only decomposition for observability — for example,
          how many of the billed output tokens were spent on internal reasoning that may
          have been summarized before being returned to you.

          - `thinking_tokens: number`

            Number of output tokens the model generated as internal reasoning, including
            the thinking-block delimiter tokens.

            Reflects the raw reasoning the model produced, not the (possibly shorter)
            summarized thinking text returned in the response body. It may differ from the model's exact
            generation count by a small number of tokens. Always ≤ `output_tokens`;
            `output_tokens - thinking_tokens` approximates the non-reasoning output.

            default: 0, minimum: 0

        - `server_tool_use: BetaServerToolUsage or null`

          The number of server tool requests.

          - `web_fetch_requests: number`

            The number of web fetch tool requests.

            default: 0, minimum: 0

          - `web_search_requests: number`

            The number of web search tool requests.

            default: 0, minimum: 0

        - `service_tier: "standard" or "priority" or "batch" or null`

          If the request used the priority, standard, or batch tier.

          - `"standard"`

          - `"priority"`

          - `"batch"`

        - `speed: "standard" or "fast" or null`

          The inference speed mode used for this request.

          - `"standard"`

          - `"fast"`

      - `incomplete_content: optional array of BetaIncompleteContentBlock`

        The block that was left out of `content` because the response stopped before the block finished. `[]` when no block was left out or the block is not shown, and in `message_start`: a streaming client builds the list from the block that closes with `incomplete: true`. Do not send an item back in a request.

        - `BetaIncompleteTextBlock object`

          - `type: "incomplete_text"`

            default: incomplete_text

          - `citations: array of BetaTextCitation or null`

            - `BetaCitationCharLocation object`

            - `BetaCitationPageLocation object`

            - `BetaCitationContentBlockLocation object`

            - `BetaCitationsWebSearchResultLocation object`

            - `BetaCitationSearchResultLocation object`

          - `text: string`

        - `BetaIncompleteThinkingBlock object`

          - `type: "incomplete_thinking"`

            default: incomplete_thinking

          - `thinking: string`

        - `BetaIncompleteToolUseBlock object`

          - `type: "incomplete_tool_use"`

            default: incomplete_tool_use

          - `name: string`

          - `partial_json: string`

            The input so far. It can be empty, and it can be invalid JSON.

          - `tool_use_id: string`

          - `toolset_name: string or null`

          - `caller: optional BetaToolUseCaller`

            Which party invoked the tool call: the model directly, or a server tool on its behalf.

            - `BetaDirectCaller object`

              Tool invocation directly from the model.

            - `BetaServerToolCaller object`

              Tool invocation generated by a server-side tool.

            - `BetaServerToolCaller20260120 object`

        - `BetaIncompleteServerToolUseBlock object`

          - `type: "incomplete_server_tool_use"`

            default: incomplete_server_tool_use

          - `name: string`

          - `partial_json: string`

            The input so far. It can be empty, and it can be invalid JSON.

          - `tool_use_id: string`

          - `caller: optional BetaToolUseCaller`

            Which party invoked the tool call: the model directly, or a server tool on its behalf.

        - `BetaIncompleteMCPToolUseBlock object`

          - `type: "incomplete_mcp_tool_use"`

            default: incomplete_mcp_tool_use

          - `name: string`

          - `partial_json: string`

            The input so far. It can be empty, and it can be invalid JSON.

          - `server_name: string`

          - `tool_use_id: string`

      - `input_transformations: optional array of BetaInputTransformation or null`

        Changes the API made to the request's input before showing it to the model,
        and blocks that failed a binding check but were left unchanged: one entry per
        block, in request order. Two entry types today. `thinking_dropped` — a
        `thinking`, `redacted_thinking` or `connector_text` block from the request's
        `messages` that was removed from the prompt instead of being shown to the
        model because it failed a binding check. `thinking_mismatch_allowed` — a
        `thinking` or `redacted_thinking` block that failed the conversation check
        (the conversation before it differs from the one it was created in, or it
        carries no record of one on a model that requires it) and was shown to the
        model all the same, because that check is not enforced for this request.
        More entry types may be added over time; ignore types you do not recognize.

        Requires `anthropic-beta: thinking-binding-controls-2026-08-01`. With this
        header, models that support extended thinking always return this array, even
        if it's empty (`[]`). Without the header, the API can still remove blocks but
        won't report them. Removed blocks don't count toward `usage.input_tokens`;
        blocks left in place do. When streaming, the array arrives in `message_start`.
        If a `message_delta` event sends the array again, use the last copy. After a
        mid-stream server-side model fallback, that copy lists the entries for the
        model that served the response.

        - `BetaThinkingDroppedInputTransformation object`

          - `type: "thinking_dropped"`

            Always `thinking_dropped` for this entry type.

            default: thinking_dropped

          - `path: string`

            Where the removed block was in your request, as `messages.{i}.content.{j}`:
            `i` indexes the `messages` array you sent and `j` that message's `content`
            array — the same form error messages use.

          - `reason: "model_binding_mismatch" or "prefix_binding_mismatch" or "organization_binding_mismatch" or "end_user_binding_mismatch"`

            Which binding check removed the block: `model_binding_mismatch` — it was
            created by a model whose reasoning the requested model may not read;
            `prefix_binding_mismatch` — the conversation before it differs from the
            conversation it was created in (the rest of that turn's consecutive thinking
            blocks are removed with it, each with this reason);
            `organization_binding_mismatch` — it was created under a different
            organization (an Anthropic organization, AWS account or Google Cloud project)
            and this organization is not one of its additional organizations;
            `end_user_binding_mismatch` — it was created for a different end user, or
            was removed by the consumer-organization binding. A block that would fail
            several checks reports one reason, in this order of precedence:
            `organization_binding_mismatch`, `end_user_binding_mismatch`,
            `model_binding_mismatch`, `prefix_binding_mismatch`.

            - `"model_binding_mismatch"`

            - `"prefix_binding_mismatch"`

            - `"organization_binding_mismatch"`

            - `"end_user_binding_mismatch"`

        - `BetaThinkingMismatchAllowedInputTransformation object`

          - `type: "thinking_mismatch_allowed"`

            Always `thinking_mismatch_allowed` for this entry type.

            default: thinking_mismatch_allowed

          - `path: string`

            Where the block is in your request, as `messages.{i}.content.{j}`:
            `i` indexes the `messages` array you sent and `j` that message's `content`
            array — the same form error messages use.

          - `reason: "model_binding_mismatch" or "prefix_binding_mismatch" or "organization_binding_mismatch" or "end_user_binding_mismatch"`

            Which binding check the block failed; the block was shown to the model all
            the same. Always `prefix_binding_mismatch` today — the conversation before
            the block differs from the conversation it was created in, or the block
            carries no record of one on a model that requires it. Were the check
            enforced for this request, the block would have been removed or the request
            rejected (`thinking.block_binding.prefix_mismatch_behavior`). A removal also
            takes the rest of that turn's consecutive thinking blocks, whereas here each
            block is checked on its own, so `thinking_mismatch_allowed` entries are a
            lower bound on what enforcement would remove.

            - `"model_binding_mismatch"`

            - `"prefix_binding_mismatch"`

            - `"organization_binding_mismatch"`

            - `"end_user_binding_mismatch"`

### Beta Compliance Review Message Details

- `BetaComplianceReviewMessageDetails object`

  A message sent to Claude.

  - `type: "message"`

  - `content: BetaComplianceReviewMessageContent or null`

    The stored request and response. Null when `content_unavailable_reason` is set. New types can appear, so accept a type that you don't know.

    - `BetaComplianceReviewCreateMessageContent object`

      A request to create a message, and its response.

      - `type: "create_message"`

      - `request: map[unknown]`

        The `POST /v1/messages` request body, without thinking blocks or unpublished fields. For a user's message from an Anthropic app, such as Claude Code, `system` is a placeholder.

      - `response: BetaMessage or null`

        The model's `Message`, without thinking blocks or unpublished fields. Null when no response was stored, for example because the client disconnected.

        - `type: "message"`

          Object type.

          For Messages, this is always `"message"`.

          default: message

        - `id: string`

          Unique object identifier.

          The format and length of IDs may change over time.

        - `container: BetaContainer or null`

          Information about the container used in this request.

          This will be non-null if a container tool (e.g. code execution) was used.

          - `id: string`

            Identifier for the container used in this request

          - `expires_at: string`

            The time at which the container will expire.

            format: date-time

          - `skills: array of BetaContainerSkill or null`

            Skills loaded in the container

            - `type: "anthropic" or "custom"`

              Type of skill - either 'anthropic' (built-in) or 'custom' (user-defined)

              - `"anthropic"`

              - `"custom"`

            - `skill_id: string`

              Skill ID

              minLength: 1, maxLength: 64

            - `version: string`

              The resolved version: a skill version ID for custom skills.

              minLength: 1, maxLength: 64

        - `content: array of BetaContentBlock`

          Content generated by the model.

          This is an array of content blocks, each of which has a `type` that determines its shape.

          Example:

          ```json
          [{"type": "text", "text": "Hi, I'm Claude."}]
          ```

          If the request input `messages` ended with an `assistant` turn, then the response `content` will continue directly from that last turn. You can use this to constrain the model's output.

          For example, if the input `messages` were:

          ```json
          [
            {"role": "user", "content": "What's the Greek name for Sun? (A) Sol (B) Helios (C) Sun"},
            {"role": "assistant", "content": "The best answer is ("}
          ]
          ```

          Then the response `content` might be:

          ```json
          [{"type": "text", "text": "B)"}]
          ```

          - `BetaTextBlock object`

            - `type: "text"`

              default: text

            - `citations: array of BetaTextCitation or null`

              Citations supporting the text block.

              The type of citation returned will depend on the type of document being cited. Citing a PDF results in `page_location`, plain text results in `char_location`, and content document results in `content_block_location`.

              - `BetaCitationCharLocation object`

                - `type: "char_location"`

                  default: char_location

                - `cited_text: string`

                - `document_index: number`

                  minimum: 0

                - `document_title: string or null`

                - `end_char_index: number`

                - `file_id: string or null`

                - `start_char_index: number`

                  minimum: 0

              - `BetaCitationPageLocation object`

                - `type: "page_location"`

                  default: page_location

                - `cited_text: string`

                - `document_index: number`

                  minimum: 0

                - `document_title: string or null`

                - `end_page_number: number`

                - `file_id: string or null`

                - `start_page_number: number`

                  minimum: 1

              - `BetaCitationContentBlockLocation object`

                - `type: "content_block_location"`

                  default: content_block_location

                - `cited_text: string`

                  The full text of the cited block range, concatenated.

                  Always equals the contents of `content[start_block_index:end_block_index]` joined together. The text block is the minimal citable unit; this field is never a substring of a single block. Not counted toward output tokens, and not counted toward input tokens when sent back in subsequent turns.

                - `document_index: number`

                  minimum: 0

                - `document_title: string or null`

                - `end_block_index: number`

                  Exclusive 0-based end index of the cited block range in the source's `content` array.

                  Always greater than `start_block_index`; a single-block citation has `end_block_index = start_block_index + 1`.

                - `file_id: string or null`

                - `start_block_index: number`

                  0-based index of the first cited block in the source's `content` array.

                  minimum: 0

              - `BetaCitationsWebSearchResultLocation object`

                - `type: "web_search_result_location"`

                  default: web_search_result_location

                - `cited_text: string`

                - `encrypted_index: string`

                - `title: string or null`

                  maxLength: 512

                - `url: string`

              - `BetaCitationSearchResultLocation object`

                - `type: "search_result_location"`

                  default: search_result_location

                - `cited_text: string`

                  The full text of the cited block range, concatenated.

                  Always equals the contents of `content[start_block_index:end_block_index]` joined together. The text block is the minimal citable unit; this field is never a substring of a single block. Not counted toward output tokens, and not counted toward input tokens when sent back in subsequent turns.

                - `end_block_index: number`

                  Exclusive 0-based end index of the cited block range in the source's `content` array.

                  Always greater than `start_block_index`; a single-block citation has `end_block_index = start_block_index + 1`.

                - `search_result_index: number`

                  0-based index of the cited search result among all `search_result` content blocks in the request, in the order they appear across messages and tool results.

                  Counted separately from `document_index`; server-side web search results are not included in this count.

                  minimum: 0

                - `source: string`

                - `start_block_index: number`

                  0-based index of the first cited block in the source's `content` array.

                  minimum: 0

                - `title: string or null`

            - `text: string`

          - `BetaThinkingBlock object`

            - `type: "thinking"`

              default: thinking

            - `signature: string`

              A value used to verify that this thinking block was generated by Claude when it is passed back to the API.

              This is an opaque field and should not be interpreted or parsed. When passing thinking blocks back to the API (required when using tools with extended thinking), pass them back exactly as received, with this field intact.

              See [extended thinking](https://platform.claude.com/docs/en/build-with-claude/extended-thinking?sdk=http) for details.

            - `thinking: string`

              The text of Claude's thinking process for this block.

          - `BetaRedactedThinkingBlock object`

            - `type: "redacted_thinking"`

              default: redacted_thinking

            - `data: string`

              The contents of this redacted thinking block, returned when portions of the model's thinking were safety-redacted. This field is opaque and encrypted, with no readable content.

              Pass `redacted_thinking` blocks back to the API unchanged when continuing a multi-turn conversation.

              See [extended thinking](https://platform.claude.com/docs/en/build-with-claude/extended-thinking?sdk=http#redacted-thinking-blocks) for details.

          - `BetaToolUseBlock object`

            - `type: "tool_use"`

              default: tool_use

            - `id: string`

              pattern: ^[a-zA-Z0-9_-]+$

            - `input: map[unknown]`

            - `name: string`

              minLength: 1

            - `caller: optional BetaDirectCaller or BetaServerToolCaller or BetaServerToolCaller20260120`

              - `BetaDirectCaller object`

                Tool invocation directly from the model.

                - `type: "direct"`

              - `BetaServerToolCaller object`

                Tool invocation generated by a server-side tool.

                - `type: "code_execution_20250825"`

                - `tool_id: string`

                  pattern: ^srvtoolu_[a-zA-Z0-9_]+$

              - `BetaServerToolCaller20260120 object`

                - `type: "code_execution_20260120"`

                - `tool_id: string`

                  pattern: ^srvtoolu_[a-zA-Z0-9_]+$

            - `toolset_name: optional string or null`

              For a toolset member tool_use, the toolset family.

              minLength: 1, maxLength: 64, pattern: ^[a-zA-Z0-9_-]+$

          - `BetaServerToolUseBlock object`

            - `type: "server_tool_use"`

              default: server_tool_use

            - `id: string`

              pattern: ^srvtoolu_[a-zA-Z0-9_]+$

            - `input: map[unknown]`

            - `name: "advisor" or "web_search" or "web_fetch" or 5 more`

              - `"advisor"`

              - `"web_search"`

              - `"web_fetch"`

              - `"code_execution"`

              - `"bash_code_execution"`

              - `"text_editor_code_execution"`

              - `"tool_search_tool_regex"`

              - `"tool_search_tool_bm25"`

            - `caller: optional BetaDirectCaller or BetaServerToolCaller or BetaServerToolCaller20260120`

              - `BetaDirectCaller object`

                Tool invocation directly from the model.

              - `BetaServerToolCaller object`

                Tool invocation generated by a server-side tool.

              - `BetaServerToolCaller20260120 object`

          - `BetaWebSearchToolResultBlock object`

            - `type: "web_search_tool_result"`

              default: web_search_tool_result

            - `content: BetaWebSearchToolResultBlockContent`

              - `BetaWebSearchToolResultErrorObject object`

                - `type: "web_search_tool_result_error"`

                  default: web_search_tool_result_error

                - `error_code: BetaWebSearchToolResultErrorCode`

                  - `"invalid_tool_input"`

                  - `"unavailable"`

                  - `"max_uses_exceeded"`

                  - `"too_many_requests"`

                  - `"query_too_long"`

                  - `"request_too_large"`

              - `array of BetaWebSearchResultBlock`

                - `type: "web_search_result"`

                  default: web_search_result

                - `encrypted_content: string`

                - `page_age: string or null`

                - `title: string`

                - `url: string`

            - `tool_use_id: string`

              pattern: ^srvtoolu_[a-zA-Z0-9_]+$

            - `caller: optional BetaDirectCaller or BetaServerToolCaller or BetaServerToolCaller20260120`

              - `BetaDirectCaller object`

                Tool invocation directly from the model.

              - `BetaServerToolCaller object`

                Tool invocation generated by a server-side tool.

              - `BetaServerToolCaller20260120 object`

          - `BetaWebFetchToolResultBlock object`

            - `type: "web_fetch_tool_result"`

              default: web_fetch_tool_result

            - `content: BetaWebFetchToolResultErrorBlock or BetaWebFetchBlock`

              - `BetaWebFetchToolResultErrorBlock object`

                - `type: "web_fetch_tool_result_error"`

                  default: web_fetch_tool_result_error

                - `error_code: BetaWebFetchToolResultErrorCode`

                  - `"invalid_tool_input"`

                  - `"url_too_long"`

                  - `"url_not_allowed"`

                  - `"url_not_in_prior_context"`

                  - `"url_not_accessible"`

                  - `"unsupported_content_type"`

                  - `"too_many_requests"`

                  - `"max_uses_exceeded"`

                  - `"unavailable"`

                  - `"content_too_large"`

              - `BetaWebFetchBlock object`

                - `type: "web_fetch_result"`

                  default: web_fetch_result

                - `content: BetaDocumentBlock`

                  - `type: "document"`

                    default: document

                  - `citations: BetaCitationConfig or null`

                    Citation configuration for the document

                    - `enabled: boolean`

                      default: false

                  - `source: BetaBase64PDFSource or BetaPlainTextSource`

                    - `BetaBase64PDFSource object`

                      - `type: "base64"`

                      - `data: string`

                        format: byte

                      - `media_type: "application/pdf"`

                    - `BetaPlainTextSource object`

                      - `type: "text"`

                      - `data: string`

                      - `media_type: "text/plain"`

                  - `title: string or null`

                    The title of the document

                - `retrieved_at: string or null`

                  ISO 8601 timestamp when the content was retrieved

                - `url: string`

                  Fetched content URL

            - `tool_use_id: string`

              pattern: ^srvtoolu_[a-zA-Z0-9_]+$

            - `caller: optional BetaDirectCaller or BetaServerToolCaller or BetaServerToolCaller20260120`

              - `BetaDirectCaller object`

                Tool invocation directly from the model.

              - `BetaServerToolCaller object`

                Tool invocation generated by a server-side tool.

              - `BetaServerToolCaller20260120 object`

          - `BetaAdvisorToolResultBlock object`

            - `type: "advisor_tool_result"`

              default: advisor_tool_result

            - `content: BetaAdvisorToolResultErrorObject or BetaAdvisorResultBlock or BetaAdvisorRedactedResultBlock`

              - `BetaAdvisorToolResultErrorObject object`

                - `type: "advisor_tool_result_error"`

                  default: advisor_tool_result_error

                - `error_code: "max_uses_exceeded" or "prompt_too_long" or "too_many_requests" or 4 more`

                  - `"max_uses_exceeded"`

                  - `"prompt_too_long"`

                  - `"too_many_requests"`

                  - `"overloaded"`

                  - `"unavailable"`

                  - `"execution_time_exceeded"`

                  - `"model_not_found"`

              - `BetaAdvisorResultBlock object`

                - `type: "advisor_result"`

                  default: advisor_result

                - `stop_reason: string or null`

                  The advisor sub-inference's stop reason (same values as the top-level message `stop_reason`). `max_tokens` indicates the advisor's output was truncated at the tool's `max_tokens` value or the advisor model's policy cap.

                - `text: string`

              - `BetaAdvisorRedactedResultBlock object`

                - `type: "advisor_redacted_result"`

                  default: advisor_redacted_result

                - `encrypted_content: string`

                  Opaque blob containing the advisor's output. Round-trip verbatim; do not inspect or modify.

                - `stop_reason: string or null`

                  The advisor sub-inference's stop reason (same values as the top-level message `stop_reason`).

            - `tool_use_id: string`

              pattern: ^srvtoolu_[a-zA-Z0-9_]+$

          - `BetaCodeExecutionToolResultBlock object`

            - `type: "code_execution_tool_result"`

              default: code_execution_tool_result

            - `content: BetaCodeExecutionToolResultBlockContent`

              - `BetaCodeExecutionToolResultErrorObject object`

                - `type: "code_execution_tool_result_error"`

                  default: code_execution_tool_result_error

                - `error_code: BetaCodeExecutionToolResultErrorCode`

                  - `"invalid_tool_input"`

                  - `"unavailable"`

                  - `"too_many_requests"`

                  - `"execution_time_exceeded"`

              - `BetaCodeExecutionResultBlock object`

                - `type: "code_execution_result"`

                  default: code_execution_result

                - `content: array of BetaCodeExecutionOutputBlock`

                  - `type: "code_execution_output"`

                    default: code_execution_output

                  - `file_id: string`

                - `return_code: number`

                - `stderr: string`

                - `stdout: string`

              - `BetaEncryptedCodeExecutionResultBlock object`

                The output and exit code of Python code that Claude ran with the code execution tool, with standard output in encrypted form.

                The API returns this block in place of `code_execution_result` when the code called the web search tool.

                See the [programmatic tool calling guide](https://platform.claude.com/docs/en/agents-and-tools/tool-use/programmatic-tool-calling?sdk=http) to learn more about programmatic tool calling.

                - `type: "encrypted_code_execution_result"`

                  default: encrypted_code_execution_result

                - `content: array of BetaCodeExecutionOutputBlock`

                  - `type: "code_execution_output"`

                    default: code_execution_output

                  - `file_id: string`

                - `encrypted_stdout: string`

                - `return_code: number`

                - `stderr: string`

            - `tool_use_id: string`

              pattern: ^srvtoolu_[a-zA-Z0-9_]+$

          - `BetaBashCodeExecutionToolResultBlock object`

            - `type: "bash_code_execution_tool_result"`

              default: bash_code_execution_tool_result

            - `content: BetaBashCodeExecutionToolResultErrorObject or BetaBashCodeExecutionResultBlock`

              - `BetaBashCodeExecutionToolResultErrorObject object`

                - `type: "bash_code_execution_tool_result_error"`

                  default: bash_code_execution_tool_result_error

                - `error_code: "invalid_tool_input" or "unavailable" or "too_many_requests" or 2 more`

                  - `"invalid_tool_input"`

                  - `"unavailable"`

                  - `"too_many_requests"`

                  - `"execution_time_exceeded"`

                  - `"output_file_too_large"`

              - `BetaBashCodeExecutionResultBlock object`

                - `type: "bash_code_execution_result"`

                  default: bash_code_execution_result

                - `content: array of BetaBashCodeExecutionOutputBlock`

                  - `type: "bash_code_execution_output"`

                    default: bash_code_execution_output

                  - `file_id: string`

                - `return_code: number`

                - `stderr: string`

                - `stdout: string`

            - `tool_use_id: string`

              pattern: ^srvtoolu_[a-zA-Z0-9_]+$

          - `BetaTextEditorCodeExecutionToolResultBlock object`

            - `type: "text_editor_code_execution_tool_result"`

              default: text_editor_code_execution_tool_result

            - `content: BetaTextEditorCodeExecutionToolResultErrorObject or BetaTextEditorCodeExecutionViewResultBlock or BetaTextEditorCodeExecutionCreateResultBlock or BetaTextEditorCodeExecutionStrReplaceResultBlock`

              - `BetaTextEditorCodeExecutionToolResultErrorObject object`

                - `type: "text_editor_code_execution_tool_result_error"`

                  default: text_editor_code_execution_tool_result_error

                - `error_code: "invalid_tool_input" or "unavailable" or "too_many_requests" or 2 more`

                  - `"invalid_tool_input"`

                  - `"unavailable"`

                  - `"too_many_requests"`

                  - `"execution_time_exceeded"`

                  - `"file_not_found"`

                - `error_message: string or null`

              - `BetaTextEditorCodeExecutionViewResultBlock object`

                - `type: "text_editor_code_execution_view_result"`

                  default: text_editor_code_execution_view_result

                - `content: string`

                - `file_type: "text" or "image" or "pdf"`

                  - `"text"`

                  - `"image"`

                  - `"pdf"`

                - `num_lines: number or null`

                - `start_line: number or null`

                - `total_lines: number or null`

              - `BetaTextEditorCodeExecutionCreateResultBlock object`

                - `type: "text_editor_code_execution_create_result"`

                  default: text_editor_code_execution_create_result

                - `is_file_update: boolean`

              - `BetaTextEditorCodeExecutionStrReplaceResultBlock object`

                - `type: "text_editor_code_execution_str_replace_result"`

                  default: text_editor_code_execution_str_replace_result

                - `lines: array of string or null`

                - `new_lines: number or null`

                - `new_start: number or null`

                - `old_lines: number or null`

                - `old_start: number or null`

            - `tool_use_id: string`

              pattern: ^srvtoolu_[a-zA-Z0-9_]+$

          - `BetaToolSearchToolResultBlock object`

            - `type: "tool_search_tool_result"`

              default: tool_search_tool_result

            - `content: BetaToolSearchToolResultErrorObject or BetaToolSearchToolSearchResultBlock`

              - `BetaToolSearchToolResultErrorObject object`

                - `type: "tool_search_tool_result_error"`

                  default: tool_search_tool_result_error

                - `error_code: "invalid_tool_input" or "unavailable" or "too_many_requests" or "execution_time_exceeded"`

                  - `"invalid_tool_input"`

                  - `"unavailable"`

                  - `"too_many_requests"`

                  - `"execution_time_exceeded"`

                - `error_message: string or null`

              - `BetaToolSearchToolSearchResultBlock object`

                - `type: "tool_search_tool_search_result"`

                  default: tool_search_tool_search_result

                - `tool_references: array of BetaToolReferenceBlock`

                  - `type: "tool_reference"`

                    default: tool_reference

                  - `tool_name: string`

                    minLength: 1, maxLength: 256, pattern: ^[a-zA-Z0-9_-]{1,256}$

            - `tool_use_id: string`

              pattern: ^srvtoolu_[a-zA-Z0-9_]+$

          - `BetaMCPToolUseBlock object`

            - `type: "mcp_tool_use"`

              default: mcp_tool_use

            - `id: string`

              pattern: ^[a-zA-Z0-9_-]+$

            - `input: map[unknown]`

            - `name: string`

              The name of the MCP tool

            - `server_name: string`

              The name of the MCP server

          - `BetaMCPToolResultBlock object`

            - `type: "mcp_tool_result"`

              default: mcp_tool_result

            - `content: string or array of BetaMCPToolResultContent`

              - `string`

              - `BetaMCPToolResultBlockContent = array of BetaMCPToolResultContent`

                - `BetaTextBlock object`

                - `BetaMCPToolResultImageBlock object`

                  An image that an MCP tool returned. A `text` block takes the place of an image that is left out.

                  - `type: "image"`

                    default: image

                  - `source: BetaBase64ImageSource`

                    The image's media type and base64 data.

                    - `BetaBase64ImageSource object`

                      - `type: "base64"`

                      - `data: string`

                        format: byte

                      - `media_type: "image/jpeg" or "image/png" or "image/gif" or "image/webp"`

                        - `"image/jpeg"`

                        - `"image/png"`

                        - `"image/gif"`

                        - `"image/webp"`

            - `is_error: boolean`

              default: false

            - `tool_use_id: string`

              pattern: ^[a-zA-Z0-9_-]+$

          - `BetaContainerUploadBlock object`

            Response model for a file uploaded to the container.

            - `type: "container_upload"`

              default: container_upload

            - `file_id: string`

          - `BetaCompactionBlock object`

            A summary that stands in for the messages it summarizes.

            A block that carries a `signature` (the compact-2026-09-04 beta) never has
            null content. A block without a `signature` has null content when no
            summary was produced. A block with null content can be sent back as
            returned, and the server ignores it.

            - `type: "compaction"`

              default: compaction

            - `content: string or null`

              The summary text, or null when no summary was produced. Never null on a block that carries a `signature`.

            - `encrypted_content: string or null`

              Opaque metadata from prior compaction, to be round-tripped verbatim

            - `signature: optional string or null`

              Signature over the summary, to be sent back with the block verbatim

            - `tool_changes: optional array of BetaResponseToolAdditionBlock or BetaResponseToolRemovalBlock or null`

              Under compact-2026-09-04, the `tool_addition` and `tool_removal` blocks that take the request's `tools` to the tool set in effect when the summarized messages end. Absent, never `[]`, when those messages held no tool block or the server did not record the changes. The request's `tools` then apply after the summary, and a caller that still needs the changes sends them itself in a `role: "system"` message after the block. Send the block back unchanged. `null` and `[]` sent back mean absent.

              - `BetaResponseToolAdditionBlock object`

                An entry of a `compaction` block's `tool_changes`: a tool the
                compacted range made available, as a reference to a `tools` entry or
                MCP toolset, or as the tool definition in effect at the end of the
                range, by value. Send it back unchanged.

                - `type: "tool_addition"`

                  default: tool_addition

                - `tool: BetaResponseToolChangeToolReference or BetaResponseToolChangeMCPToolReference or BetaResponseToolChangeMCPToolsetReference or BetaToolChangeToolDefinition`

                  The tool made available: a reference to a `tools` entry or MCP toolset, or a `tool_definition` carrying the definition by value.

                  - `BetaResponseToolChangeToolReference object`

                    Reference to a single tool, by the name the model uses to call it, as
                    a `compaction` block's `tool_changes` entry reports it: a tool
                    declared in `tools` or defined by an earlier `tool_addition` block.
                    Send it back unchanged with the block.

                    - `type: "tool_reference"`

                      default: tool_reference

                    - `name: string`

                  - `BetaResponseToolChangeMCPToolReference object`

                    Reference to a single MCP tool, by its server and its name on that
                    server, as a `compaction` block's `tool_changes` entry reports it.
                    Send it back unchanged with the block.

                    - `type: "mcp_tool_reference"`

                      default: mcp_tool_reference

                    - `name: string`

                    - `server_name: string`

                  - `BetaResponseToolChangeMCPToolsetReference object`

                    Reference to every tool in the named MCP server's toolset, as a
                    `compaction` block's `tool_changes` entry reports it. Send it back
                    unchanged with the block.

                    - `type: "mcp_toolset_reference"`

                      default: mcp_toolset_reference

                    - `server_name: string`

                  - `BetaToolChangeToolDefinition object`

                    A tool defined by value, as a `compaction` block's `tool_changes` entry
                    reports it: `definition` is the tool's definition as it was sent, in the
                    form of a `tools` entry, without `cache_control`. Send it back unchanged
                    with the block.

                    - `type: "tool_definition"`

                      default: tool_definition

                    - `definition: BetaResponseToolUnion`

                      - `BetaResponseTool object`

                        A custom tool definition, as sent.

                        - `type: optional "custom" or null`

                        - `input_schema: BetaResponseToolInputSchema`

                          [JSON schema](https://json-schema.org/draft/2020-12) for this tool's input.

                          This defines the shape of the `input` that your tool accepts and that the model will produce.

                          - `type: "object"`

                          - `properties: optional map[unknown] or null`

                          - `required: optional array of string or null`

                        - `name: string`

                          Name of the tool.

                          This is how the tool will be called by the model and in `tool_use` blocks.

                          minLength: 1, maxLength: 128, pattern: ^[a-zA-Z0-9_-]{1,128}$

                        - `allowed_callers: optional array of "direct" or "code_execution_20250825" or "code_execution_20260120" or "code_execution_20260521"`

                          - `"direct"`

                          - `"code_execution_20250825"`

                          - `"code_execution_20260120"`

                          - `"code_execution_20260521"`

                        - `defer_loading: optional boolean`

                          If true, tool will not be included in initial system prompt. Only loaded when returned via tool_reference from tool search.

                        - `description: optional string`

                          Description of what this tool does.

                          Tool descriptions should be as detailed as possible. The more information that the model has about what the tool is and how to use it, the better it will perform. You can use natural language descriptions to reinforce important aspects of the tool input JSON schema.

                        - `eager_input_streaming: optional boolean or null`

                          Enable eager input streaming for this tool. When true, tool input parameters will be streamed incrementally as they are generated, and types will be inferred on-the-fly rather than buffering the full JSON output. When false, streaming is disabled for this tool even if the fine-grained-tool-streaming beta is active. When null (default), uses the default behavior based on beta headers.

                        - `input_examples: optional array of map[unknown]`

                        - `strict: optional boolean`

                          When true, guarantees schema validation on tool names and inputs

                      - `BetaToolBash20241022 object`

                        - `type: "bash_20241022"`

                        - `name: "bash"`

                          Name of the tool.

                          This is how the tool will be called by the model and in `tool_use` blocks.

                        - `allowed_callers: optional array of "direct" or "code_execution_20250825" or "code_execution_20260120" or "code_execution_20260521"`

                          - `"direct"`

                          - `"code_execution_20250825"`

                          - `"code_execution_20260120"`

                          - `"code_execution_20260521"`

                        - `cache_control: optional BetaCacheControlEphemeral or null`

                          Create a cache control breakpoint at this content block.

                          - `type: "ephemeral"`

                          - `ttl: optional "5m" or "1h"`

                            The time-to-live for the cache control breakpoint.

                            This may be one the following values:

                            - `5m`: 5 minutes
                            - `1h`: 1 hour

                            Defaults to `5m`. See [prompt caching pricing](https://platform.claude.com/docs/en/build-with-claude/prompt-caching?sdk=http) for details.

                            - `"5m"`

                            - `"1h"`

                        - `defer_loading: optional boolean`

                          If true, tool will not be included in initial system prompt. Only loaded when returned via tool_reference from tool search.

                        - `input_examples: optional array of map[unknown]`

                        - `strict: optional boolean`

                          When true, guarantees schema validation on tool names and inputs

                      - `BetaToolBash20250124 object`

                        - `type: "bash_20250124"`

                        - `name: "bash"`

                          Name of the tool.

                          This is how the tool will be called by the model and in `tool_use` blocks.

                        - `allowed_callers: optional array of "direct" or "code_execution_20250825" or "code_execution_20260120" or "code_execution_20260521"`

                          - `"direct"`

                          - `"code_execution_20250825"`

                          - `"code_execution_20260120"`

                          - `"code_execution_20260521"`

                        - `cache_control: optional BetaCacheControlEphemeral or null`

                          Create a cache control breakpoint at this content block.

                        - `defer_loading: optional boolean`

                          If true, tool will not be included in initial system prompt. Only loaded when returned via tool_reference from tool search.

                        - `input_examples: optional array of map[unknown]`

                        - `strict: optional boolean`

                          When true, guarantees schema validation on tool names and inputs

                      - `BetaCodeExecutionTool20250522 object`

                        - `type: "code_execution_20250522"`

                        - `name: "code_execution"`

                          Name of the tool.

                          This is how the tool will be called by the model and in `tool_use` blocks.

                        - `allowed_callers: optional array of "direct" or "code_execution_20250825" or "code_execution_20260120" or "code_execution_20260521"`

                          - `"direct"`

                          - `"code_execution_20250825"`

                          - `"code_execution_20260120"`

                          - `"code_execution_20260521"`

                        - `cache_control: optional BetaCacheControlEphemeral or null`

                          Create a cache control breakpoint at this content block.

                        - `defer_loading: optional boolean`

                          If true, tool will not be included in initial system prompt. Only loaded when returned via tool_reference from tool search.

                        - `strict: optional boolean`

                          When true, guarantees schema validation on tool names and inputs

                      - `BetaCodeExecutionTool20250825 object`

                        - `type: "code_execution_20250825"`

                        - `name: "code_execution"`

                          Name of the tool.

                          This is how the tool will be called by the model and in `tool_use` blocks.

                        - `allowed_callers: optional array of "direct" or "code_execution_20250825" or "code_execution_20260120" or "code_execution_20260521"`

                          - `"direct"`

                          - `"code_execution_20250825"`

                          - `"code_execution_20260120"`

                          - `"code_execution_20260521"`

                        - `cache_control: optional BetaCacheControlEphemeral or null`

                          Create a cache control breakpoint at this content block.

                        - `defer_loading: optional boolean`

                          If true, tool will not be included in initial system prompt. Only loaded when returned via tool_reference from tool search.

                        - `strict: optional boolean`

                          When true, guarantees schema validation on tool names and inputs

                      - `BetaCodeExecutionTool20260120 object`

                        A `tools` entry for the code execution tool, version `code_execution_20260120`. It adds REPL state persistence to version `code_execution_20250825`.

                        REPL state persistence applies with programmatic tool calling. With it, the Python interpreter state, such as variable bindings, persists across requests that reuse the container.

                        See the [code execution tool guide](https://platform.claude.com/docs/en/agents-and-tools/tool-use/code-execution-tool?sdk=http#tool-versions) to learn what each tool version adds.

                        - `type: "code_execution_20260120"`

                        - `name: "code_execution"`

                          Name of the tool.

                          This is how the tool will be called by the model and in `tool_use` blocks.

                        - `allowed_callers: optional array of "direct" or "code_execution_20250825" or "code_execution_20260120" or "code_execution_20260521"`

                          - `"direct"`

                          - `"code_execution_20250825"`

                          - `"code_execution_20260120"`

                          - `"code_execution_20260521"`

                        - `cache_control: optional BetaCacheControlEphemeral or null`

                          Create a cache control breakpoint at this content block.

                        - `defer_loading: optional boolean`

                          If true, tool will not be included in initial system prompt. Only loaded when returned via tool_reference from tool search.

                        - `strict: optional boolean`

                          When true, guarantees schema validation on tool names and inputs

                      - `BetaCodeExecutionTool20260521 object`

                        Code execution tool with REPL state persistence.

                        - `type: "code_execution_20260521"`

                        - `name: "code_execution"`

                          Name of the tool.

                          This is how the tool will be called by the model and in `tool_use` blocks.

                        - `allowed_callers: optional array of "direct" or "code_execution_20250825" or "code_execution_20260120" or "code_execution_20260521"`

                          - `"direct"`

                          - `"code_execution_20250825"`

                          - `"code_execution_20260120"`

                          - `"code_execution_20260521"`

                        - `cache_control: optional BetaCacheControlEphemeral or null`

                          Create a cache control breakpoint at this content block.

                        - `defer_loading: optional boolean`

                          If true, tool will not be included in initial system prompt. Only loaded when returned via tool_reference from tool search.

                        - `strict: optional boolean`

                          When true, guarantees schema validation on tool names and inputs

                      - `BetaBrowserToolset20260801 object`

                        The browser toolset: a single `tools[]` entry (carrying no
                        `name`) that declares the browser tool family. The model is served
                        the family's tool with any members disabled via `configs` removed
                        from its schema.

                        - `type: "browser_toolset_20260801"`

                        - `cache_control: optional BetaCacheControlEphemeral or null`

                          Create a cache control breakpoint at this content block.

                        - `configs: optional BetaBrowserToolsetConfigs or null`

                          Sparse per-member overrides, keyed by member name. Absent, null, and {} are equivalent; a member's defaults apply wherever its key is absent.

                          - `type: optional BetaBrowserTypeConfig or null`

                            `type`'s config overrides.

                            - `defer_loading: optional boolean or null`

                              Defer loading for this member. Must resolve to the same value on every enabled member of the toolset.

                            - `enabled: optional boolean or null`

                              Whether this member is offered to the model. Default is per member, per the toolset's documentation. A member whose enabled resolves false is withheld from the served schema.

                          - `close_tab: optional BetaBrowserCloseTabConfig or null`

                            `close_tab`'s config overrides.

                            - `defer_loading: optional boolean or null`

                              Defer loading for this member. Must resolve to the same value on every enabled member of the toolset.

                            - `enabled: optional boolean or null`

                              Whether this member is offered to the model. Default is per member, per the toolset's documentation. A member whose enabled resolves false is withheld from the served schema.

                          - `double_click: optional BetaBrowserDoubleClickConfig or null`

                            `double_click`'s config overrides.

                            - `defer_loading: optional boolean or null`

                              Defer loading for this member. Must resolve to the same value on every enabled member of the toolset.

                            - `enabled: optional boolean or null`

                              Whether this member is offered to the model. Default is per member, per the toolset's documentation. A member whose enabled resolves false is withheld from the served schema.

                          - `file_upload: optional BetaBrowserFileUploadConfig or null`

                            `file_upload`'s config overrides.

                            - `defer_loading: optional boolean or null`

                              Defer loading for this member. Must resolve to the same value on every enabled member of the toolset.

                            - `enabled: optional boolean or null`

                              Whether this member is offered to the model. Default is per member, per the toolset's documentation. A member whose enabled resolves false is withheld from the served schema.

                          - `find: optional BetaBrowserFindConfig or null`

                            `find`'s config overrides.

                            - `defer_loading: optional boolean or null`

                              Defer loading for this member. Must resolve to the same value on every enabled member of the toolset.

                            - `enabled: optional boolean or null`

                              Whether this member is offered to the model. Default is per member, per the toolset's documentation. A member whose enabled resolves false is withheld from the served schema.

                          - `form_input: optional BetaBrowserFormInputConfig or null`

                            `form_input`'s config overrides.

                            - `defer_loading: optional boolean or null`

                              Defer loading for this member. Must resolve to the same value on every enabled member of the toolset.

                            - `enabled: optional boolean or null`

                              Whether this member is offered to the model. Default is per member, per the toolset's documentation. A member whose enabled resolves false is withheld from the served schema.

                          - `get_page_text: optional BetaBrowserGetPageTextConfig or null`

                            `get_page_text`'s config overrides.

                            - `defer_loading: optional boolean or null`

                              Defer loading for this member. Must resolve to the same value on every enabled member of the toolset.

                            - `enabled: optional boolean or null`

                              Whether this member is offered to the model. Default is per member, per the toolset's documentation. A member whose enabled resolves false is withheld from the served schema.

                          - `hold_key: optional BetaBrowserHoldKeyConfig or null`

                            `hold_key`'s config overrides.

                            - `defer_loading: optional boolean or null`

                              Defer loading for this member. Must resolve to the same value on every enabled member of the toolset.

                            - `enabled: optional boolean or null`

                              Whether this member is offered to the model. Default is per member, per the toolset's documentation. A member whose enabled resolves false is withheld from the served schema.

                          - `hover: optional BetaBrowserHoverConfig or null`

                            `hover`'s config overrides.

                            - `defer_loading: optional boolean or null`

                              Defer loading for this member. Must resolve to the same value on every enabled member of the toolset.

                            - `enabled: optional boolean or null`

                              Whether this member is offered to the model. Default is per member, per the toolset's documentation. A member whose enabled resolves false is withheld from the served schema.

                          - `javascript_exec: optional BetaBrowserJavaScriptExecConfig or null`

                            `javascript_exec`'s config overrides.

                            - `defer_loading: optional boolean or null`

                              Defer loading for this member. Must resolve to the same value on every enabled member of the toolset.

                            - `enabled: optional boolean or null`

                              Whether this member is offered to the model. Default is per member, per the toolset's documentation. A member whose enabled resolves false is withheld from the served schema.

                          - `key: optional BetaBrowserKeyConfig or null`

                            `key`'s config overrides.

                            - `defer_loading: optional boolean or null`

                              Defer loading for this member. Must resolve to the same value on every enabled member of the toolset.

                            - `enabled: optional boolean or null`

                              Whether this member is offered to the model. Default is per member, per the toolset's documentation. A member whose enabled resolves false is withheld from the served schema.

                          - `left_click: optional BetaBrowserLeftClickConfig or null`

                            `left_click`'s config overrides.

                            - `defer_loading: optional boolean or null`

                              Defer loading for this member. Must resolve to the same value on every enabled member of the toolset.

                            - `enabled: optional boolean or null`

                              Whether this member is offered to the model. Default is per member, per the toolset's documentation. A member whose enabled resolves false is withheld from the served schema.

                          - `left_click_drag: optional BetaBrowserLeftClickDragConfig or null`

                            `left_click_drag`'s config overrides.

                            - `defer_loading: optional boolean or null`

                              Defer loading for this member. Must resolve to the same value on every enabled member of the toolset.

                            - `enabled: optional boolean or null`

                              Whether this member is offered to the model. Default is per member, per the toolset's documentation. A member whose enabled resolves false is withheld from the served schema.

                          - `left_mouse_down: optional BetaBrowserLeftMouseDownConfig or null`

                            `left_mouse_down`'s config overrides.

                            - `defer_loading: optional boolean or null`

                              Defer loading for this member. Must resolve to the same value on every enabled member of the toolset.

                            - `enabled: optional boolean or null`

                              Whether this member is offered to the model. Default is per member, per the toolset's documentation. A member whose enabled resolves false is withheld from the served schema.

                          - `left_mouse_up: optional BetaBrowserLeftMouseUpConfig or null`

                            `left_mouse_up`'s config overrides.

                            - `defer_loading: optional boolean or null`

                              Defer loading for this member. Must resolve to the same value on every enabled member of the toolset.

                            - `enabled: optional boolean or null`

                              Whether this member is offered to the model. Default is per member, per the toolset's documentation. A member whose enabled resolves false is withheld from the served schema.

                          - `list_tabs: optional BetaBrowserListTabsConfig or null`

                            `list_tabs`'s config overrides.

                            - `defer_loading: optional boolean or null`

                              Defer loading for this member. Must resolve to the same value on every enabled member of the toolset.

                            - `enabled: optional boolean or null`

                              Whether this member is offered to the model. Default is per member, per the toolset's documentation. A member whose enabled resolves false is withheld from the served schema.

                          - `middle_click: optional BetaBrowserMiddleClickConfig or null`

                            `middle_click`'s config overrides.

                            - `defer_loading: optional boolean or null`

                              Defer loading for this member. Must resolve to the same value on every enabled member of the toolset.

                            - `enabled: optional boolean or null`

                              Whether this member is offered to the model. Default is per member, per the toolset's documentation. A member whose enabled resolves false is withheld from the served schema.

                          - `mouse_move: optional BetaBrowserMouseMoveConfig or null`

                            `mouse_move`'s config overrides.

                            - `defer_loading: optional boolean or null`

                              Defer loading for this member. Must resolve to the same value on every enabled member of the toolset.

                            - `enabled: optional boolean or null`

                              Whether this member is offered to the model. Default is per member, per the toolset's documentation. A member whose enabled resolves false is withheld from the served schema.

                          - `navigate: optional BetaBrowserNavigateConfig or null`

                            `navigate`'s config overrides.

                            - `defer_loading: optional boolean or null`

                              Defer loading for this member. Must resolve to the same value on every enabled member of the toolset.

                            - `enabled: optional boolean or null`

                              Whether this member is offered to the model. Default is per member, per the toolset's documentation. A member whose enabled resolves false is withheld from the served schema.

                          - `new_tab: optional BetaBrowserNewTabConfig or null`

                            `new_tab`'s config overrides.

                            - `defer_loading: optional boolean or null`

                              Defer loading for this member. Must resolve to the same value on every enabled member of the toolset.

                            - `enabled: optional boolean or null`

                              Whether this member is offered to the model. Default is per member, per the toolset's documentation. A member whose enabled resolves false is withheld from the served schema.

                          - `read_console: optional BetaBrowserReadConsoleConfig or null`

                            `read_console`'s config overrides.

                            - `defer_loading: optional boolean or null`

                              Defer loading for this member. Must resolve to the same value on every enabled member of the toolset.

                            - `enabled: optional boolean or null`

                              Whether this member is offered to the model. Default is per member, per the toolset's documentation. A member whose enabled resolves false is withheld from the served schema.

                          - `read_network: optional BetaBrowserReadNetworkConfig or null`

                            `read_network`'s config overrides.

                            - `defer_loading: optional boolean or null`

                              Defer loading for this member. Must resolve to the same value on every enabled member of the toolset.

                            - `enabled: optional boolean or null`

                              Whether this member is offered to the model. Default is per member, per the toolset's documentation. A member whose enabled resolves false is withheld from the served schema.

                          - `read_page: optional BetaBrowserReadPageConfig or null`

                            `read_page`'s config overrides.

                            - `defer_loading: optional boolean or null`

                              Defer loading for this member. Must resolve to the same value on every enabled member of the toolset.

                            - `enabled: optional boolean or null`

                              Whether this member is offered to the model. Default is per member, per the toolset's documentation. A member whose enabled resolves false is withheld from the served schema.

                          - `right_click: optional BetaBrowserRightClickConfig or null`

                            `right_click`'s config overrides.

                            - `defer_loading: optional boolean or null`

                              Defer loading for this member. Must resolve to the same value on every enabled member of the toolset.

                            - `enabled: optional boolean or null`

                              Whether this member is offered to the model. Default is per member, per the toolset's documentation. A member whose enabled resolves false is withheld from the served schema.

                          - `screenshot: optional BetaBrowserScreenshotConfig or null`

                            `screenshot`'s config overrides.

                            - `defer_loading: optional boolean or null`

                              Defer loading for this member. Must resolve to the same value on every enabled member of the toolset.

                            - `enabled: optional boolean or null`

                              Whether this member is offered to the model. Default is per member, per the toolset's documentation. A member whose enabled resolves false is withheld from the served schema.

                          - `scroll: optional BetaBrowserScrollConfig or null`

                            `scroll`'s config overrides.

                            - `defer_loading: optional boolean or null`

                              Defer loading for this member. Must resolve to the same value on every enabled member of the toolset.

                            - `enabled: optional boolean or null`

                              Whether this member is offered to the model. Default is per member, per the toolset's documentation. A member whose enabled resolves false is withheld from the served schema.

                          - `scroll_to: optional BetaBrowserScrollToConfig or null`

                            `scroll_to`'s config overrides.

                            - `defer_loading: optional boolean or null`

                              Defer loading for this member. Must resolve to the same value on every enabled member of the toolset.

                            - `enabled: optional boolean or null`

                              Whether this member is offered to the model. Default is per member, per the toolset's documentation. A member whose enabled resolves false is withheld from the served schema.

                          - `switch_tab: optional BetaBrowserSwitchTabConfig or null`

                            `switch_tab`'s config overrides.

                            - `defer_loading: optional boolean or null`

                              Defer loading for this member. Must resolve to the same value on every enabled member of the toolset.

                            - `enabled: optional boolean or null`

                              Whether this member is offered to the model. Default is per member, per the toolset's documentation. A member whose enabled resolves false is withheld from the served schema.

                          - `triple_click: optional BetaBrowserTripleClickConfig or null`

                            `triple_click`'s config overrides.

                            - `defer_loading: optional boolean or null`

                              Defer loading for this member. Must resolve to the same value on every enabled member of the toolset.

                            - `enabled: optional boolean or null`

                              Whether this member is offered to the model. Default is per member, per the toolset's documentation. A member whose enabled resolves false is withheld from the served schema.

                          - `wait: optional BetaBrowserWaitConfig or null`

                            `wait`'s config overrides.

                            - `defer_loading: optional boolean or null`

                              Defer loading for this member. Must resolve to the same value on every enabled member of the toolset.

                            - `enabled: optional boolean or null`

                              Whether this member is offered to the model. Default is per member, per the toolset's documentation. A member whose enabled resolves false is withheld from the served schema.

                          - `zoom: optional BetaBrowserZoomConfig or null`

                            `zoom`'s config overrides.

                            - `defer_loading: optional boolean or null`

                              Defer loading for this member. Must resolve to the same value on every enabled member of the toolset.

                            - `enabled: optional boolean or null`

                              Whether this member is offered to the model. Default is per member, per the toolset's documentation. A member whose enabled resolves false is withheld from the served schema.

                      - `BetaToolComputerUse20241022 object`

                        - `type: "computer_20241022"`

                        - `display_height_px: number`

                          The height of the display in pixels.

                          minimum: 1

                        - `display_width_px: number`

                          The width of the display in pixels.

                          minimum: 1

                        - `name: "computer"`

                          Name of the tool.

                          This is how the tool will be called by the model and in `tool_use` blocks.

                        - `allowed_callers: optional array of "direct" or "code_execution_20250825" or "code_execution_20260120" or "code_execution_20260521"`

                          - `"direct"`

                          - `"code_execution_20250825"`

                          - `"code_execution_20260120"`

                          - `"code_execution_20260521"`

                        - `cache_control: optional BetaCacheControlEphemeral or null`

                          Create a cache control breakpoint at this content block.

                        - `defer_loading: optional boolean`

                          If true, tool will not be included in initial system prompt. Only loaded when returned via tool_reference from tool search.

                        - `display_number: optional number or null`

                          The X11 display number (e.g. 0, 1) for the display.

                          minimum: 0

                        - `input_examples: optional array of map[unknown]`

                        - `strict: optional boolean`

                          When true, guarantees schema validation on tool names and inputs

                      - `BetaMemoryTool20250818 object`

                        - `type: "memory_20250818"`

                        - `name: "memory"`

                          Name of the tool.

                          This is how the tool will be called by the model and in `tool_use` blocks.

                        - `allowed_callers: optional array of "direct" or "code_execution_20250825" or "code_execution_20260120" or "code_execution_20260521"`

                          - `"direct"`

                          - `"code_execution_20250825"`

                          - `"code_execution_20260120"`

                          - `"code_execution_20260521"`

                        - `cache_control: optional BetaCacheControlEphemeral or null`

                          Create a cache control breakpoint at this content block.

                        - `defer_loading: optional boolean`

                          If true, tool will not be included in initial system prompt. Only loaded when returned via tool_reference from tool search.

                        - `input_examples: optional array of map[unknown]`

                        - `strict: optional boolean`

                          When true, guarantees schema validation on tool names and inputs

                      - `BetaToolComputerUse20250124 object`

                        - `type: "computer_20250124"`

                        - `display_height_px: number`

                          The height of the display in pixels.

                          minimum: 1

                        - `display_width_px: number`

                          The width of the display in pixels.

                          minimum: 1

                        - `name: "computer"`

                          Name of the tool.

                          This is how the tool will be called by the model and in `tool_use` blocks.

                        - `allowed_callers: optional array of "direct" or "code_execution_20250825" or "code_execution_20260120" or "code_execution_20260521"`

                          - `"direct"`

                          - `"code_execution_20250825"`

                          - `"code_execution_20260120"`

                          - `"code_execution_20260521"`

                        - `cache_control: optional BetaCacheControlEphemeral or null`

                          Create a cache control breakpoint at this content block.

                        - `defer_loading: optional boolean`

                          If true, tool will not be included in initial system prompt. Only loaded when returned via tool_reference from tool search.

                        - `display_number: optional number or null`

                          The X11 display number (e.g. 0, 1) for the display.

                          minimum: 0

                        - `input_examples: optional array of map[unknown]`

                        - `strict: optional boolean`

                          When true, guarantees schema validation on tool names and inputs

                      - `BetaToolTextEditor20241022 object`

                        - `type: "text_editor_20241022"`

                        - `name: "str_replace_editor"`

                          Name of the tool.

                          This is how the tool will be called by the model and in `tool_use` blocks.

                        - `allowed_callers: optional array of "direct" or "code_execution_20250825" or "code_execution_20260120" or "code_execution_20260521"`

                          - `"direct"`

                          - `"code_execution_20250825"`

                          - `"code_execution_20260120"`

                          - `"code_execution_20260521"`

                        - `cache_control: optional BetaCacheControlEphemeral or null`

                          Create a cache control breakpoint at this content block.

                        - `defer_loading: optional boolean`

                          If true, tool will not be included in initial system prompt. Only loaded when returned via tool_reference from tool search.

                        - `input_examples: optional array of map[unknown]`

                        - `strict: optional boolean`

                          When true, guarantees schema validation on tool names and inputs

                      - `BetaToolComputerUse20251124 object`

                        - `type: "computer_20251124"`

                        - `display_height_px: number`

                          The height of the display in pixels.

                          minimum: 1

                        - `display_width_px: number`

                          The width of the display in pixels.

                          minimum: 1

                        - `name: "computer"`

                          Name of the tool.

                          This is how the tool will be called by the model and in `tool_use` blocks.

                        - `allowed_callers: optional array of "direct" or "code_execution_20250825" or "code_execution_20260120" or "code_execution_20260521"`

                          - `"direct"`

                          - `"code_execution_20250825"`

                          - `"code_execution_20260120"`

                          - `"code_execution_20260521"`

                        - `cache_control: optional BetaCacheControlEphemeral or null`

                          Create a cache control breakpoint at this content block.

                        - `defer_loading: optional boolean`

                          If true, tool will not be included in initial system prompt. Only loaded when returned via tool_reference from tool search.

                        - `display_number: optional number or null`

                          The X11 display number (e.g. 0, 1) for the display.

                          minimum: 0

                        - `enable_zoom: optional boolean`

                          Whether to enable an action to take a zoomed-in screenshot of the screen.

                        - `input_examples: optional array of map[unknown]`

                        - `strict: optional boolean`

                          When true, guarantees schema validation on tool names and inputs

                      - `BetaComputerToolset20260801 object`

                        The computer toolset: a single `tools[]` entry (carrying no
                        `name`) that declares the computer tool family. The model is
                        served the family's tool with any members disabled via `configs`
                        removed from its schema. Every member is enabled by default, zoom
                        included. The single-tool options `display_number` and
                        `enable_zoom` are not fields of a toolset entry — it carries only
                        `type`, `configs`, and `cache_control`; zoom is controlled
                        via `configs.zoom.enabled`.

                        - `type: "computer_toolset_20260801"`

                        - `cache_control: optional BetaCacheControlEphemeral or null`

                          Create a cache control breakpoint at this content block.

                        - `configs: optional BetaComputerToolsetConfigs or null`

                          Sparse per-member overrides, keyed by member name. Absent, null, and {} are equivalent; a member's defaults apply wherever its key is absent.

                          - `type: optional BetaComputerTypeConfig or null`

                            `type`'s config overrides.

                            - `defer_loading: optional boolean or null`

                              Defer loading for this member. Must resolve to the same value on every enabled member of the toolset.

                            - `enabled: optional boolean or null`

                              Whether this member is offered to the model. Default is per member, per the toolset's documentation. A member whose enabled resolves false is withheld from the served schema.

                          - `cursor_position: optional BetaComputerCursorPositionConfig or null`

                            `cursor_position`'s config overrides.

                            - `defer_loading: optional boolean or null`

                              Defer loading for this member. Must resolve to the same value on every enabled member of the toolset.

                            - `enabled: optional boolean or null`

                              Whether this member is offered to the model. Default is per member, per the toolset's documentation. A member whose enabled resolves false is withheld from the served schema.

                          - `double_click: optional BetaComputerDoubleClickConfig or null`

                            `double_click`'s config overrides.

                            - `defer_loading: optional boolean or null`

                              Defer loading for this member. Must resolve to the same value on every enabled member of the toolset.

                            - `enabled: optional boolean or null`

                              Whether this member is offered to the model. Default is per member, per the toolset's documentation. A member whose enabled resolves false is withheld from the served schema.

                          - `hold_key: optional BetaComputerHoldKeyConfig or null`

                            `hold_key`'s config overrides.

                            - `defer_loading: optional boolean or null`

                              Defer loading for this member. Must resolve to the same value on every enabled member of the toolset.

                            - `enabled: optional boolean or null`

                              Whether this member is offered to the model. Default is per member, per the toolset's documentation. A member whose enabled resolves false is withheld from the served schema.

                          - `key: optional BetaComputerKeyConfig or null`

                            `key`'s config overrides.

                            - `defer_loading: optional boolean or null`

                              Defer loading for this member. Must resolve to the same value on every enabled member of the toolset.

                            - `enabled: optional boolean or null`

                              Whether this member is offered to the model. Default is per member, per the toolset's documentation. A member whose enabled resolves false is withheld from the served schema.

                          - `left_click: optional BetaComputerLeftClickConfig or null`

                            `left_click`'s config overrides.

                            - `defer_loading: optional boolean or null`

                              Defer loading for this member. Must resolve to the same value on every enabled member of the toolset.

                            - `enabled: optional boolean or null`

                              Whether this member is offered to the model. Default is per member, per the toolset's documentation. A member whose enabled resolves false is withheld from the served schema.

                          - `left_click_drag: optional BetaComputerLeftClickDragConfig or null`

                            `left_click_drag`'s config overrides.

                            - `defer_loading: optional boolean or null`

                              Defer loading for this member. Must resolve to the same value on every enabled member of the toolset.

                            - `enabled: optional boolean or null`

                              Whether this member is offered to the model. Default is per member, per the toolset's documentation. A member whose enabled resolves false is withheld from the served schema.

                          - `left_mouse_down: optional BetaComputerLeftMouseDownConfig or null`

                            `left_mouse_down`'s config overrides.

                            - `defer_loading: optional boolean or null`

                              Defer loading for this member. Must resolve to the same value on every enabled member of the toolset.

                            - `enabled: optional boolean or null`

                              Whether this member is offered to the model. Default is per member, per the toolset's documentation. A member whose enabled resolves false is withheld from the served schema.

                          - `left_mouse_up: optional BetaComputerLeftMouseUpConfig or null`

                            `left_mouse_up`'s config overrides.

                            - `defer_loading: optional boolean or null`

                              Defer loading for this member. Must resolve to the same value on every enabled member of the toolset.

                            - `enabled: optional boolean or null`

                              Whether this member is offered to the model. Default is per member, per the toolset's documentation. A member whose enabled resolves false is withheld from the served schema.

                          - `middle_click: optional BetaComputerMiddleClickConfig or null`

                            `middle_click`'s config overrides.

                            - `defer_loading: optional boolean or null`

                              Defer loading for this member. Must resolve to the same value on every enabled member of the toolset.

                            - `enabled: optional boolean or null`

                              Whether this member is offered to the model. Default is per member, per the toolset's documentation. A member whose enabled resolves false is withheld from the served schema.

                          - `mouse_move: optional BetaComputerMouseMoveConfig or null`

                            `mouse_move`'s config overrides.

                            - `defer_loading: optional boolean or null`

                              Defer loading for this member. Must resolve to the same value on every enabled member of the toolset.

                            - `enabled: optional boolean or null`

                              Whether this member is offered to the model. Default is per member, per the toolset's documentation. A member whose enabled resolves false is withheld from the served schema.

                          - `right_click: optional BetaComputerRightClickConfig or null`

                            `right_click`'s config overrides.

                            - `defer_loading: optional boolean or null`

                              Defer loading for this member. Must resolve to the same value on every enabled member of the toolset.

                            - `enabled: optional boolean or null`

                              Whether this member is offered to the model. Default is per member, per the toolset's documentation. A member whose enabled resolves false is withheld from the served schema.

                          - `screenshot: optional BetaComputerScreenshotConfig or null`

                            `screenshot`'s config overrides.

                            - `defer_loading: optional boolean or null`

                              Defer loading for this member. Must resolve to the same value on every enabled member of the toolset.

                            - `enabled: optional boolean or null`

                              Whether this member is offered to the model. Default is per member, per the toolset's documentation. A member whose enabled resolves false is withheld from the served schema.

                          - `scroll: optional BetaComputerScrollConfig or null`

                            `scroll`'s config overrides.

                            - `defer_loading: optional boolean or null`

                              Defer loading for this member. Must resolve to the same value on every enabled member of the toolset.

                            - `enabled: optional boolean or null`

                              Whether this member is offered to the model. Default is per member, per the toolset's documentation. A member whose enabled resolves false is withheld from the served schema.

                          - `triple_click: optional BetaComputerTripleClickConfig or null`

                            `triple_click`'s config overrides.

                            - `defer_loading: optional boolean or null`

                              Defer loading for this member. Must resolve to the same value on every enabled member of the toolset.

                            - `enabled: optional boolean or null`

                              Whether this member is offered to the model. Default is per member, per the toolset's documentation. A member whose enabled resolves false is withheld from the served schema.

                          - `wait: optional BetaComputerWaitConfig or null`

                            `wait`'s config overrides.

                            - `defer_loading: optional boolean or null`

                              Defer loading for this member. Must resolve to the same value on every enabled member of the toolset.

                            - `enabled: optional boolean or null`

                              Whether this member is offered to the model. Default is per member, per the toolset's documentation. A member whose enabled resolves false is withheld from the served schema.

                          - `zoom: optional BetaComputerZoomConfig or null`

                            `zoom`'s config overrides.

                            - `defer_loading: optional boolean or null`

                              Defer loading for this member. Must resolve to the same value on every enabled member of the toolset.

                            - `enabled: optional boolean or null`

                              Whether this member is offered to the model. Default is per member, per the toolset's documentation. A member whose enabled resolves false is withheld from the served schema.

                      - `BetaToolTextEditor20250124 object`

                        - `type: "text_editor_20250124"`

                        - `name: "str_replace_editor"`

                          Name of the tool.

                          This is how the tool will be called by the model and in `tool_use` blocks.

                        - `allowed_callers: optional array of "direct" or "code_execution_20250825" or "code_execution_20260120" or "code_execution_20260521"`

                          - `"direct"`

                          - `"code_execution_20250825"`

                          - `"code_execution_20260120"`

                          - `"code_execution_20260521"`

                        - `cache_control: optional BetaCacheControlEphemeral or null`

                          Create a cache control breakpoint at this content block.

                        - `defer_loading: optional boolean`

                          If true, tool will not be included in initial system prompt. Only loaded when returned via tool_reference from tool search.

                        - `input_examples: optional array of map[unknown]`

                        - `strict: optional boolean`

                          When true, guarantees schema validation on tool names and inputs

                      - `BetaToolTextEditor20250429 object`

                        - `type: "text_editor_20250429"`

                        - `name: "str_replace_based_edit_tool"`

                          Name of the tool.

                          This is how the tool will be called by the model and in `tool_use` blocks.

                        - `allowed_callers: optional array of "direct" or "code_execution_20250825" or "code_execution_20260120" or "code_execution_20260521"`

                          - `"direct"`

                          - `"code_execution_20250825"`

                          - `"code_execution_20260120"`

                          - `"code_execution_20260521"`

                        - `cache_control: optional BetaCacheControlEphemeral or null`

                          Create a cache control breakpoint at this content block.

                        - `defer_loading: optional boolean`

                          If true, tool will not be included in initial system prompt. Only loaded when returned via tool_reference from tool search.

                        - `input_examples: optional array of map[unknown]`

                        - `strict: optional boolean`

                          When true, guarantees schema validation on tool names and inputs

                      - `BetaToolTextEditor20250728 object`

                        - `type: "text_editor_20250728"`

                        - `name: "str_replace_based_edit_tool"`

                          Name of the tool.

                          This is how the tool will be called by the model and in `tool_use` blocks.

                        - `allowed_callers: optional array of "direct" or "code_execution_20250825" or "code_execution_20260120" or "code_execution_20260521"`

                          - `"direct"`

                          - `"code_execution_20250825"`

                          - `"code_execution_20260120"`

                          - `"code_execution_20260521"`

                        - `cache_control: optional BetaCacheControlEphemeral or null`

                          Create a cache control breakpoint at this content block.

                        - `defer_loading: optional boolean`

                          If true, tool will not be included in initial system prompt. Only loaded when returned via tool_reference from tool search.

                        - `input_examples: optional array of map[unknown]`

                        - `max_characters: optional number or null`

                          Maximum number of characters to display when viewing a file. If not specified, defaults to displaying the full file.

                          minimum: 1

                        - `strict: optional boolean`

                          When true, guarantees schema validation on tool names and inputs

                      - `BetaWebSearchTool20250305 object`

                        - `type: "web_search_20250305"`

                        - `name: "web_search"`

                          Name of the tool.

                          This is how the tool will be called by the model and in `tool_use` blocks.

                        - `allowed_callers: optional array of "direct" or "code_execution_20250825" or "code_execution_20260120" or "code_execution_20260521"`

                          - `"direct"`

                          - `"code_execution_20250825"`

                          - `"code_execution_20260120"`

                          - `"code_execution_20260521"`

                        - `allowed_domains: optional array of string or null`

                          If provided, only these domains will be included in results. Cannot be used alongside `blocked_domains`.

                        - `blocked_domains: optional array of string or null`

                          If provided, these domains will never appear in results. Cannot be used alongside `allowed_domains`.

                        - `cache_control: optional BetaCacheControlEphemeral or null`

                          Create a cache control breakpoint at this content block.

                        - `defer_loading: optional boolean`

                          If true, tool will not be included in initial system prompt. Only loaded when returned via tool_reference from tool search.

                        - `max_uses: optional number or null`

                          Maximum number of times the tool can be used in the API request.

                          minimum: 1

                        - `strict: optional boolean`

                          When true, guarantees schema validation on tool names and inputs

                        - `user_location: optional BetaUserLocation or null`

                          Parameters for the user's location. Used to provide more relevant search results.

                          - `type: "approximate"`

                          - `city: optional string or null`

                            The city of the user.

                            minLength: 1, maxLength: 255

                          - `country: optional string or null`

                            The two letter [ISO country code](https://en.wikipedia.org/wiki/ISO_3166-1_alpha-2) of the user.

                            minLength: 2, maxLength: 2

                          - `region: optional string or null`

                            The region of the user.

                            minLength: 1, maxLength: 255

                          - `timezone: optional string or null`

                            The [IANA timezone](https://nodatime.org/TimeZones) of the user.

                            minLength: 1, maxLength: 255

                      - `BetaWebFetchTool20250910 object`

                        - `type: "web_fetch_20250910"`

                        - `name: "web_fetch"`

                          Name of the tool.

                          This is how the tool will be called by the model and in `tool_use` blocks.

                        - `allowed_callers: optional array of "direct" or "code_execution_20250825" or "code_execution_20260120" or "code_execution_20260521"`

                          - `"direct"`

                          - `"code_execution_20250825"`

                          - `"code_execution_20260120"`

                          - `"code_execution_20260521"`

                        - `allowed_domains: optional array of string or null`

                          List of domains to allow fetching from

                        - `blocked_domains: optional array of string or null`

                          List of domains to block fetching from

                        - `cache_control: optional BetaCacheControlEphemeral or null`

                          Create a cache control breakpoint at this content block.

                        - `citations: optional BetaCitationsConfigParam or null`

                          Citations configuration for fetched documents. Citations are disabled by default.

                          - `enabled: optional boolean`

                        - `defer_loading: optional boolean`

                          If true, tool will not be included in initial system prompt. Only loaded when returned via tool_reference from tool search.

                        - `max_content_tokens: optional number or null`

                          Maximum number of tokens used by including web page text content in the context. The limit is approximate and does not apply to binary content such as PDFs.

                          minimum: 1

                        - `max_uses: optional number or null`

                          Maximum number of times the tool can be used in the API request.

                          minimum: 1

                        - `strict: optional boolean`

                          When true, guarantees schema validation on tool names and inputs

                        - `url_sources: optional BetaWebFetchURLSources or null`

                          Which sources contribute to the set of URLs the tool may fetch. Omitted means every source.

                          - `client_tool_results: optional BetaWebFetchURLSourceAll or BetaWebFetchURLSourceNone or BetaWebFetchURLSourceOnly or BetaWebFetchURLSourceExcept`

                            Which client tools' results contribute fetchable URLs: "all", "none", or an only or except list of client tool names from tools[].

                            - `BetaWebFetchURLSourceAll object`

                              The `url_sources` variant under which a source contributes in
                              full: every result of the tool filter's source, or all user input.

                              - `type: "all"`

                            - `BetaWebFetchURLSourceNone object`

                              The `url_sources` variant under which a source contributes nothing:
                              no result of the tool filter's source, or no user input.

                              - `type: "none"`

                            - `BetaWebFetchURLSourceOnly object`

                              The tool filter variant under which only the named tools' results
                              contribute.

                              - `type: "only"`

                              - `tools: array of BetaWebFetchURLSourceToolReference`

                                - `type: "tool_reference"`

                                - `name: string`

                            - `BetaWebFetchURLSourceExcept object`

                              The tool filter variant under which every result but the named
                              tools' contributes.

                              - `type: "except"`

                              - `tools: array of BetaWebFetchURLSourceToolReference`

                                - `type: "tool_reference"`

                                - `name: string`

                          - `server_tool_results: optional BetaWebFetchURLSourceAll or BetaWebFetchURLSourceNone or BetaWebFetchURLSourceOnly or BetaWebFetchURLSourceExcept`

                            Which server tools' results contribute fetchable URLs: "all", "none", or an only or except list of server tool names from tools[]; only web_search and web_fetch results ever contribute.

                            - `BetaWebFetchURLSourceAll object`

                              The `url_sources` variant under which a source contributes in
                              full: every result of the tool filter's source, or all user input.

                            - `BetaWebFetchURLSourceNone object`

                              The `url_sources` variant under which a source contributes nothing:
                              no result of the tool filter's source, or no user input.

                            - `BetaWebFetchURLSourceOnly object`

                              The tool filter variant under which only the named tools' results
                              contribute.

                            - `BetaWebFetchURLSourceExcept object`

                              The tool filter variant under which every result but the named
                              tools' contributes.

                          - `user_input: optional BetaWebFetchURLSourceAll or BetaWebFetchURLSourceNone`

                            Whether URLs in user messages are fetchable: "all" or "none".

                            - `BetaWebFetchURLSourceAll object`

                              The `url_sources` variant under which a source contributes in
                              full: every result of the tool filter's source, or all user input.

                            - `BetaWebFetchURLSourceNone object`

                              The `url_sources` variant under which a source contributes nothing:
                              no result of the tool filter's source, or no user input.

                      - `BetaWebSearchTool20260209 object`

                        - `type: "web_search_20260209"`

                        - `name: "web_search"`

                          Name of the tool.

                          This is how the tool will be called by the model and in `tool_use` blocks.

                        - `allowed_callers: optional array of "direct" or "code_execution_20250825" or "code_execution_20260120" or "code_execution_20260521"`

                          - `"direct"`

                          - `"code_execution_20250825"`

                          - `"code_execution_20260120"`

                          - `"code_execution_20260521"`

                        - `allowed_domains: optional array of string or null`

                          If provided, only these domains will be included in results. Cannot be used alongside `blocked_domains`.

                        - `blocked_domains: optional array of string or null`

                          If provided, these domains will never appear in results. Cannot be used alongside `allowed_domains`.

                        - `cache_control: optional BetaCacheControlEphemeral or null`

                          Create a cache control breakpoint at this content block.

                        - `defer_loading: optional boolean`

                          If true, tool will not be included in initial system prompt. Only loaded when returned via tool_reference from tool search.

                        - `max_uses: optional number or null`

                          Maximum number of times the tool can be used in the API request.

                          minimum: 1

                        - `strict: optional boolean`

                          When true, guarantees schema validation on tool names and inputs

                        - `user_location: optional BetaUserLocation or null`

                          Parameters for the user's location. Used to provide more relevant search results.

                      - `BetaWebFetchTool20260209 object`

                        - `type: "web_fetch_20260209"`

                        - `name: "web_fetch"`

                          Name of the tool.

                          This is how the tool will be called by the model and in `tool_use` blocks.

                        - `allowed_callers: optional array of "direct" or "code_execution_20250825" or "code_execution_20260120" or "code_execution_20260521"`

                          - `"direct"`

                          - `"code_execution_20250825"`

                          - `"code_execution_20260120"`

                          - `"code_execution_20260521"`

                        - `allowed_domains: optional array of string or null`

                          List of domains to allow fetching from

                        - `blocked_domains: optional array of string or null`

                          List of domains to block fetching from

                        - `cache_control: optional BetaCacheControlEphemeral or null`

                          Create a cache control breakpoint at this content block.

                        - `citations: optional BetaCitationsConfigParam or null`

                          Citations configuration for fetched documents. Citations are disabled by default.

                        - `defer_loading: optional boolean`

                          If true, tool will not be included in initial system prompt. Only loaded when returned via tool_reference from tool search.

                        - `max_content_tokens: optional number or null`

                          Maximum number of tokens used by including web page text content in the context. The limit is approximate and does not apply to binary content such as PDFs.

                          minimum: 1

                        - `max_uses: optional number or null`

                          Maximum number of times the tool can be used in the API request.

                          minimum: 1

                        - `strict: optional boolean`

                          When true, guarantees schema validation on tool names and inputs

                        - `url_sources: optional BetaWebFetchURLSources or null`

                          Which sources contribute to the set of URLs the tool may fetch. Omitted means every source.

                      - `BetaWebFetchTool20260309 object`

                        Web fetch tool with use_cache parameter for bypassing cached content.

                        - `type: "web_fetch_20260309"`

                        - `name: "web_fetch"`

                          Name of the tool.

                          This is how the tool will be called by the model and in `tool_use` blocks.

                        - `allowed_callers: optional array of "direct" or "code_execution_20250825" or "code_execution_20260120" or "code_execution_20260521"`

                          - `"direct"`

                          - `"code_execution_20250825"`

                          - `"code_execution_20260120"`

                          - `"code_execution_20260521"`

                        - `allowed_domains: optional array of string or null`

                          List of domains to allow fetching from

                        - `blocked_domains: optional array of string or null`

                          List of domains to block fetching from

                        - `cache_control: optional BetaCacheControlEphemeral or null`

                          Create a cache control breakpoint at this content block.

                        - `citations: optional BetaCitationsConfigParam or null`

                          Citations configuration for fetched documents. Citations are disabled by default.

                        - `defer_loading: optional boolean`

                          If true, tool will not be included in initial system prompt. Only loaded when returned via tool_reference from tool search.

                        - `max_content_tokens: optional number or null`

                          Maximum number of tokens used by including web page text content in the context. The limit is approximate and does not apply to binary content such as PDFs.

                          minimum: 1

                        - `max_uses: optional number or null`

                          Maximum number of times the tool can be used in the API request.

                          minimum: 1

                        - `strict: optional boolean`

                          When true, guarantees schema validation on tool names and inputs

                        - `url_sources: optional BetaWebFetchURLSources or null`

                          Which sources contribute to the set of URLs the tool may fetch. Omitted means every source.

                        - `use_cache: optional boolean`

                          Whether to use cached content. Set to false to bypass the cache and fetch fresh content. Only set to false when the user explicitly requests fresh content or when fetching rapidly-changing sources.

                      - `BetaWebSearchTool20260318 object`

                        - `type: "web_search_20260318"`

                        - `name: "web_search"`

                          Name of the tool.

                          This is how the tool will be called by the model and in `tool_use` blocks.

                        - `allowed_callers: optional array of "direct" or "code_execution_20250825" or "code_execution_20260120" or "code_execution_20260521"`

                          - `"direct"`

                          - `"code_execution_20250825"`

                          - `"code_execution_20260120"`

                          - `"code_execution_20260521"`

                        - `allowed_domains: optional array of string or null`

                          If provided, only these domains will be included in results. Cannot be used alongside `blocked_domains`.

                        - `blocked_domains: optional array of string or null`

                          If provided, these domains will never appear in results. Cannot be used alongside `allowed_domains`.

                        - `cache_control: optional BetaCacheControlEphemeral or null`

                          Create a cache control breakpoint at this content block.

                        - `defer_loading: optional boolean`

                          If true, tool will not be included in initial system prompt. Only loaded when returned via tool_reference from tool search.

                        - `max_uses: optional number or null`

                          Maximum number of times the tool can be used in the API request.

                          minimum: 1

                        - `response_inclusion: optional "full" or "excluded"`

                          How this tool's result blocks appear in the API response when the result was consumed by a completed code_execution call in the same turn. 'full' returns the complete content (default). 'excluded' drops the nested server_tool_use and result block pair entirely. Results from direct calls, or from code_execution calls that paused before completing, are always returned in full so they can be sent back on the next turn.

                          - `"full"`

                          - `"excluded"`

                        - `strict: optional boolean`

                          When true, guarantees schema validation on tool names and inputs

                        - `user_location: optional BetaUserLocation or null`

                          Parameters for the user's location. Used to provide more relevant search results.

                      - `BetaWebFetchTool20260318 object`

                        - `type: "web_fetch_20260318"`

                        - `name: "web_fetch"`

                          Name of the tool.

                          This is how the tool will be called by the model and in `tool_use` blocks.

                        - `allowed_callers: optional array of "direct" or "code_execution_20250825" or "code_execution_20260120" or "code_execution_20260521"`

                          - `"direct"`

                          - `"code_execution_20250825"`

                          - `"code_execution_20260120"`

                          - `"code_execution_20260521"`

                        - `allowed_domains: optional array of string or null`

                          List of domains to allow fetching from

                        - `blocked_domains: optional array of string or null`

                          List of domains to block fetching from

                        - `cache_control: optional BetaCacheControlEphemeral or null`

                          Create a cache control breakpoint at this content block.

                        - `citations: optional BetaCitationsConfigParam or null`

                          Citations configuration for fetched documents. Citations are disabled by default.

                        - `defer_loading: optional boolean`

                          If true, tool will not be included in initial system prompt. Only loaded when returned via tool_reference from tool search.

                        - `max_content_tokens: optional number or null`

                          Maximum number of tokens used by including web page text content in the context. The limit is approximate and does not apply to binary content such as PDFs.

                          minimum: 1

                        - `max_uses: optional number or null`

                          Maximum number of times the tool can be used in the API request.

                          minimum: 1

                        - `response_inclusion: optional "full" or "excluded"`

                          How this tool's result blocks appear in the API response when the result was consumed by a completed code_execution call in the same turn. 'full' returns the complete content (default). 'excluded' drops the nested server_tool_use and result block pair entirely. Results from direct calls, or from code_execution calls that paused before completing, are always returned in full so they can be sent back on the next turn.

                          - `"full"`

                          - `"excluded"`

                        - `strict: optional boolean`

                          When true, guarantees schema validation on tool names and inputs

                        - `url_sources: optional BetaWebFetchURLSources or null`

                          Which sources contribute to the set of URLs the tool may fetch. Omitted means every source.

                        - `use_cache: optional boolean`

                          Whether to use cached content. Set to false to bypass the cache and fetch fresh content. Only set to false when the user explicitly requests fresh content or when fetching rapidly-changing sources.

                      - `BetaAdvisorTool20260301 object`

                        - `type: "advisor_20260301"`

                        - `model: Model`

                          The model that will complete your prompt.

                          See [models](https://docs.anthropic.com/en/docs/models-overview) for additional details and options.

                          - `"claude-opus-5-6"`

                            Powerful intelligence for coding, knowledge work, and long-running agents

                          - `"claude-sonnet-5-6"`

                            Efficient model for coding and agents

                          - `"claude-fable-5-2"`

                            Built for the most ambitious work in coding, enterprise workflows, and the sciences

                          - `"claude-mythos-5-2"`

                            Built for the most demanding cybersecurity and life sciences research, available through verification programs

                          - `"claude-haiku-5-5"`

                            Fastest model for high-volume, real-time tasks

                          - `"claude-sonnet-5-5"`

                            Efficient model for coding and agents

                          - `"claude-fable-5-1"`

                            Frontier intelligence for ambitious tasks across coding, scientific discovery, and enterprise workflows

                          - `"claude-opus-5-5"`

                            Powerful intelligence for coding, knowledge work, and long-running agents

                          - `"claude-mythos-5-1"`

                            Our most capable model for cybersecurity and biology research, available through trusted access programs

                          - `"claude-sonnet-5"`

                            Efficient model for coding and agents

                          - `"claude-fable-5"`

                            Next generation of intelligence for the hardest knowledge work and coding problems

                          - `"claude-mythos-5"`

                            Most capable model for cybersecurity and biology research

                          - `"claude-opus-5"`

                            Powerful intelligence for long-running agents and coding

                          - `"claude-opus-4-8"`

                            Powerful intelligence for long-running agents and coding

                          - `"claude-opus-4-7"`

                            Powerful intelligence for long-running agents and coding

                          - `"claude-opus-4-6"`

                            Powerful intelligence for long-running agents and coding

                          - `"claude-sonnet-4-6"`

                            Best combination of speed and intelligence

                          - `"claude-haiku-4-5"`

                          - `"claude-haiku-4-5-20251001"`

                          - `"claude-opus-4-5"`

                            **Deprecated**: Will reach end-of-life on January 22, 2027. Please migrate to claude-opus-5-5. Visit https://docs.anthropic.com/en/docs/resources/model-deprecations for more information.

                            Powerful intelligence for long-running agents and coding

                          - `"claude-opus-4-5-20251101"`

                            **Deprecated**: Will reach end-of-life on January 22, 2027. Please migrate to claude-opus-5-5. Visit https://docs.anthropic.com/en/docs/resources/model-deprecations for more information.

                            Powerful intelligence for long-running agents and coding

                          - `string`

                        - `name: "advisor"`

                          Name of the tool.

                          This is how the tool will be called by the model and in `tool_use` blocks.

                        - `allowed_callers: optional array of "direct" or "code_execution_20250825" or "code_execution_20260120" or "code_execution_20260521"`

                          - `"direct"`

                          - `"code_execution_20250825"`

                          - `"code_execution_20260120"`

                          - `"code_execution_20260521"`

                        - `cache_control: optional BetaCacheControlEphemeral or null`

                          Create a cache control breakpoint at this content block.

                        - `caching: optional BetaCacheControlEphemeral or null`

                          Caching for the advisor's own prompt. When set, each advisor call writes a cache entry at the given TTL so subsequent calls in the same conversation read the stable prefix. When omitted, the advisor prompt is not cached.

                        - `defer_loading: optional boolean`

                          If true, tool will not be included in initial system prompt. Only loaded when returned via tool_reference from tool search.

                        - `max_tokens: optional number or null`

                          Bounds the advisor's total output (thinking + text) per call. When the advisor hits this cap, the returned advisor_result or advisor_redacted_result block carries stop_reason='max_tokens', and a truncation note is appended to the advice text the worker model sees (inside the encrypted blob in redacted mode). When set, the API also passes the advisor its remaining-token budget, so the advisor shapes its output toward the cap. When omitted, the advisor model's default output cap applies and the API doesn't pass a budget.

                          minimum: 1024

                        - `max_uses: optional number or null`

                          Maximum number of times the tool can be used in the API request.

                          minimum: 1

                        - `strict: optional boolean`

                          When true, guarantees schema validation on tool names and inputs

                      - `BetaToolSearchToolBM25_20251119 object`

                        - `type: "tool_search_tool_bm25_20251119" or "tool_search_tool_bm25"`

                          - `"tool_search_tool_bm25_20251119"`

                          - `"tool_search_tool_bm25"`

                        - `name: "tool_search_tool_bm25"`

                          Name of the tool.

                          This is how the tool will be called by the model and in `tool_use` blocks.

                        - `allowed_callers: optional array of "direct" or "code_execution_20250825" or "code_execution_20260120" or "code_execution_20260521"`

                          - `"direct"`

                          - `"code_execution_20250825"`

                          - `"code_execution_20260120"`

                          - `"code_execution_20260521"`

                        - `cache_control: optional BetaCacheControlEphemeral or null`

                          Create a cache control breakpoint at this content block.

                        - `defer_loading: optional boolean`

                          If true, tool will not be included in initial system prompt. Only loaded when returned via tool_reference from tool search.

                        - `strict: optional boolean`

                          When true, guarantees schema validation on tool names and inputs

                      - `BetaToolSearchToolRegex20251119 object`

                        - `type: "tool_search_tool_regex_20251119" or "tool_search_tool_regex"`

                          - `"tool_search_tool_regex_20251119"`

                          - `"tool_search_tool_regex"`

                        - `name: "tool_search_tool_regex"`

                          Name of the tool.

                          This is how the tool will be called by the model and in `tool_use` blocks.

                        - `allowed_callers: optional array of "direct" or "code_execution_20250825" or "code_execution_20260120" or "code_execution_20260521"`

                          - `"direct"`

                          - `"code_execution_20250825"`

                          - `"code_execution_20260120"`

                          - `"code_execution_20260521"`

                        - `cache_control: optional BetaCacheControlEphemeral or null`

                          Create a cache control breakpoint at this content block.

                        - `defer_loading: optional boolean`

                          If true, tool will not be included in initial system prompt. Only loaded when returned via tool_reference from tool search.

                        - `strict: optional boolean`

                          When true, guarantees schema validation on tool names and inputs

                      - `BetaMCPToolset object`

                        Configuration for a group of tools from an MCP server.

                        Allows configuring enabled status and defer_loading for all tools
                        from an MCP server, with optional per-tool overrides.

                        - `type: "mcp_toolset"`

                        - `mcp_server_name: string`

                          Name of the MCP server to configure tools for

                          minLength: 1, maxLength: 255

                        - `cache_control: optional BetaCacheControlEphemeral or null`

                          Create a cache control breakpoint at this content block.

                        - `configs: optional map[BetaMCPToolConfig] or null`

                          Configuration overrides for specific tools, keyed by tool name

                          - `defer_loading: optional boolean`

                          - `enabled: optional boolean`

                        - `default_config: optional BetaMCPToolDefaultConfig`

                          Default configuration applied to all tools from this server

                          - `defer_loading: optional boolean`

                          - `enabled: optional boolean`

                        - `tools: optional array of BetaMCPToolParam or null`

                          The server's tool listing, pinned: when present, the server is not asked for its tools before sampling and exactly these entries, with `default_config` and `configs` applied, are the toolset's tools. Copy it from the `mcp_tool_listing` block of an earlier response.

                          - `input_schema: map[unknown]`

                            The tool's input schema as the MCP server lists it, verbatim.

                          - `name: string`

                            The tool's name as the MCP server lists it (not prefixed with the server name).

                            minLength: 1

                          - `description: optional string or null`

                            The tool's description as the MCP server lists it.

                      - `BetaWaitTool20261101 object`

                        The tool that the model calls when it has nothing to do until a running
                        tool call has a result.

                        Declare it from the first request of a conversation, so that `tools` does not
                        change midway. A request must declare it once `messages` holds a `tool_result`
                        whose `status` is `running`, or a later result for the same call.

                        The API does not wait. After a `wait` call, send your next request when a
                        result is ready, or when any `timeout_seconds` in the `wait` call's input or
                        your `max_wait_seconds` has passed. In that request, answer the `wait` call
                        with a `tool_result` of its own, and send each ready result as a `tool_result`
                        with the `tool_use_id` of the call that it belongs to.

                        - `type: "wait_20261101"`

                        - `name: "wait"`

                          Name of the tool.

                          This is how the tool will be called by the model and in `tool_use` blocks.

                        - `cache_control: optional BetaCacheControlEphemeral or null`

                          Create a cache control breakpoint at this content block.

                        - `max_wait_seconds: optional number`

                          The longest that one wait may last, in seconds. The model is told this limit. The API does not enforce it, so your code must end the wait.

                          minimum: 1, maximum: 86400

              - `BetaResponseToolRemovalBlock object`

                An entry of a `compaction` block's `tool_changes`: a tool of the
                request's `tools` (or an MCP tool or toolset) that the compacted range
                withdrew. Send it back unchanged.

                - `type: "tool_removal"`

                  default: tool_removal

                - `tool: BetaResponseToolChangeToolReference or BetaResponseToolChangeMCPToolReference or BetaResponseToolChangeMCPToolsetReference`

                  A reference to the withdrawn `tools` entry, MCP tool or MCP toolset.

                  - `BetaResponseToolChangeToolReference object`

                    Reference to a single tool, by the name the model uses to call it, as
                    a `compaction` block's `tool_changes` entry reports it: a tool
                    declared in `tools` or defined by an earlier `tool_addition` block.
                    Send it back unchanged with the block.

                  - `BetaResponseToolChangeMCPToolReference object`

                    Reference to a single MCP tool, by its server and its name on that
                    server, as a `compaction` block's `tool_changes` entry reports it.
                    Send it back unchanged with the block.

                  - `BetaResponseToolChangeMCPToolsetReference object`

                    Reference to every tool in the named MCP server's toolset, as a
                    `compaction` block's `tool_changes` entry reports it. Send it back
                    unchanged with the block.

          - `BetaFallbackBlock object`

            Marks the point in `content` where one model's output gives way to the next.

            One block appears per hop where a preceding model actually ran this turn and
            declined. A turn where no preceding model ran and declined has no such
            boundary and carries no block — the signal for whether a fallback model
            served the response is the presence of a `fallback_message` entry in
            `usage.iterations`, not this block.

            The block is treated like a server-tool content block for streaming: it
            arrives via the standard `content_block_start` / `content_block_stop`
            pair and carries no deltas.

            - `type: "fallback"`

              default: fallback

            - `from: BetaFallbackInfo`

              The model whose output ends at this point — the model that declined at this hop. When the declining hop is the requested model, its `model` echoes the top-level `model` string the caller sent (alias or canonical); when the declining hop is a fallback model, its `model` is that model's canonical id.

              - `model: Model`

                The model that will complete your prompt.

                See [models](https://docs.anthropic.com/en/docs/models-overview) for additional details and options.

            - `to: BetaFallbackInfo`

              The fallback model producing the content that follows this block. Its `model` is always the canonical id.

            - `trigger: BetaFallbackRefusalTrigger`

              What caused the `from` model to hand over at this hop.

              - `type: "refusal"`

                default: refusal

              - `category: "cyber" or "bio" or "frontier_llm" or 3 more or null`

                The policy category that triggered the `from` model's refusal at this hop. `null` when the refusal doesn't map to a named category. Same vocabulary as `stop_details.category`.

                - `"cyber"`

                  The request could enable cyber harm, such as malware or exploit development. Benign cybersecurity work can also trigger this category.

                - `"bio"`

                  The request could enable biological harm, such as dangerous lab methods. Beneficial life sciences work can also trigger this category.

                - `"frontier_llm"`

                  The request may involve work that could speed up frontier AI development. Adjacent AI research work can also trigger this category.

                - `"reasoning_extraction"`

                  The request asks the model to reproduce its internal reasoning in the response text. To get reasoning in a structured form instead, use [adaptive thinking](https://platform.claude.com/docs/en/build-with-claude/adaptive-thinking?sdk=http).

                - `"general_harms"`

                  The request could be related to an area that was determined as harmful. Benign work might sometimes trigger this category.

                - `"cryptanalysis"`

                  The request could help with research aimed at breaking widely used cryptography deployed in real-world systems, including legacy or deprecated schemes, or at solving the math problems that this cryptography relies on. Benign math and cybersecurity work can also trigger this category.

          - `BetaMCPToolListingBlock object`

            The tool listing the server fetched from an MCP server while producing
            this response. Send the assistant message back unchanged, this block
            included, so later requests use this listing instead of asking the MCP
            server again.

            - `type: "mcp_tool_listing"`

              default: mcp_tool_listing

            - `mcp_server_name: string`

            - `tools: array of BetaMCPTool`

              - `input_schema: map[unknown]`

              - `name: string`

              - `description: optional string`

        - `context_management: BetaContextManagementResponse or null`

          Context management response.

          Information about context management strategies applied during the request.

          - `applied_edits: array of BetaClearToolUses20250919EditResponse or BetaClearThinking20251015EditResponse`

            List of context management edits that were applied.

            - `BetaClearToolUses20250919EditResponse object`

              - `type: "clear_tool_uses_20250919"`

                The type of context management edit applied.

                default: clear_tool_uses_20250919

              - `cleared_input_tokens: number`

                Number of input tokens cleared by this edit.

                minimum: 0

              - `cleared_tool_uses: number`

                Number of tool uses that were cleared.

                minimum: 0

            - `BetaClearThinking20251015EditResponse object`

              - `type: "clear_thinking_20251015"`

                The type of context management edit applied.

                default: clear_thinking_20251015

              - `cleared_input_tokens: number`

                Number of input tokens cleared by this edit.

                minimum: 0

              - `cleared_thinking_turns: number`

                Number of thinking turns that were cleared.

                minimum: 0

        - `diagnostics: BetaDiagnostics or null`

          Request-level diagnostics. `null` when the request did not supply `diagnostics`, or when it did and no prompt-cache divergence was detected.

          - `cache_miss_reason: BetaCacheMissReason or null`

            Explains why the prompt cache could not fully reuse the prefix from the request identified by `diagnostics.previous_message_id`. `null` means diagnosis is still pending — the response was serialized before the background comparison completed.

            - `BetaCacheMissModelChanged object`

              A `cache_miss_reason` for a request whose `model` or `speed` differs from the previous request's.

              See the [cache diagnostics guide](https://platform.claude.com/docs/en/build-with-claude/cache-diagnostics?sdk=http#cache-miss-reason-types) to learn what to change for each reason.

              - `type: "model_changed"`

                default: model_changed

              - `cache_missed_input_tokens: number`

                Approximate number of input tokens that would have been read from cache had the prefix matched the previous request.

            - `BetaCacheMissSystemChanged object`

              A `cache_miss_reason` for a request whose `system` differs from the previous request's.

              See the [cache diagnostics guide](https://platform.claude.com/docs/en/build-with-claude/cache-diagnostics?sdk=http#cache-miss-reason-types) to learn what to change for each reason.

              - `type: "system_changed"`

                default: system_changed

              - `cache_missed_input_tokens: number`

                Approximate number of input tokens that would have been read from cache had the prefix matched the previous request.

            - `BetaCacheMissToolsChanged object`

              A `cache_miss_reason` for a request whose `tools` differ from the previous request's, for example because tools were added, removed, or reordered.

              See the [cache diagnostics guide](https://platform.claude.com/docs/en/build-with-claude/cache-diagnostics?sdk=http#cache-miss-reason-types) to learn what to change for each reason.

              - `type: "tools_changed"`

                default: tools_changed

              - `cache_missed_input_tokens: number`

                Approximate number of input tokens that would have been read from cache had the prefix matched the previous request.

            - `BetaCacheMissMessagesChanged object`

              A `cache_miss_reason` for a request whose `messages` differ from the previous request's in an earlier entry, instead of only having entries appended. The `model`, `system`, and `tools` match.

              See the [cache diagnostics guide](https://platform.claude.com/docs/en/build-with-claude/cache-diagnostics?sdk=http#cache-miss-reason-types) to learn what to change for each reason.

              - `type: "messages_changed"`

                default: messages_changed

              - `cache_missed_input_tokens: number`

                Approximate number of input tokens that would have been read from cache had the prefix matched the previous request.

            - `BetaCacheMissPreviousMessageNotFound object`

              A `cache_miss_reason` for when the API doesn't have a stored record of the request that `diagnostics.previous_message_id` references.

              This doesn't mean that this request changed.

              See the [cache diagnostics guide](https://platform.claude.com/docs/en/build-with-claude/cache-diagnostics?sdk=http#cache-miss-reason-types) to learn what to change for each reason.

              - `type: "previous_message_not_found"`

                default: previous_message_not_found

            - `BetaCacheMissUnavailable object`

              A `cache_miss_reason` for when the API can't give a diagnosis. The request itself was processed normally.

              This includes a request whose `model`, `system`, and `tools` match the previous request's but whose other prompt-affecting parameters, such as `thinking` or `tool_choice`, differ.

              See the [cache diagnostics guide](https://platform.claude.com/docs/en/build-with-claude/cache-diagnostics?sdk=http#cache-miss-reason-types) to learn what to change for each reason.

              - `type: "unavailable"`

                default: unavailable

        - `model: Model`

          The model that will complete your prompt.

          See [models](https://docs.anthropic.com/en/docs/models-overview) for additional details and options.

        - `role: "assistant"`

          Conversational role of the generated message.

          This will always be `"assistant"`.

          default: assistant

        - `stop_details: BetaStopDetails or null`

          Structured information about why model output stopped.

          This is `null` when the `stop_reason` has no additional detail to report.

          - `BetaRefusalStopDetails object`

            Structured information about a refusal.

            - `type: "refusal"`

              default: refusal

            - `category: "cyber" or "bio" or "frontier_llm" or 3 more or null`

              The policy category that triggered the refusal.

              `null` when the refusal doesn't map to a named category.

              - `"cyber"`

                The request could enable cyber harm, such as malware or exploit development. Benign cybersecurity work can also trigger this category.

              - `"bio"`

                The request could enable biological harm, such as dangerous lab methods. Beneficial life sciences work can also trigger this category.

              - `"frontier_llm"`

                The request may involve work that could speed up frontier AI development. Adjacent AI research work can also trigger this category.

              - `"reasoning_extraction"`

                The request asks the model to reproduce its internal reasoning in the response text. To get reasoning in a structured form instead, use [adaptive thinking](https://platform.claude.com/docs/en/build-with-claude/adaptive-thinking?sdk=http).

              - `"general_harms"`

                The request could be related to an area that was determined as harmful. Benign work might sometimes trigger this category.

              - `"cryptanalysis"`

                The request could help with research aimed at breaking widely used cryptography deployed in real-world systems, including legacy or deprecated schemes, or at solving the math problems that this cryptography relies on. Benign math and cybersecurity work can also trigger this category.

            - `explanation: string or null`

              Human-readable explanation of the refusal.

              This text is not guaranteed to be stable. `null` when no explanation is available for the category.

            - `fallback_credit_token: string or null`

              Opaque code that refunds the cache-miss cost when retrying this refused
              request on the fallback model. Pass it as `fallback_credit_token` on the
              retry request. Expires 5 minutes after the refusal.

              The retry is sent either with the same request body (`system`, `messages`,
              `tools`, and other render-shaping fields), or with the same body plus one
              appended `assistant` message whose content is the partial text (with any
              trailing whitespace stripped from the final text block) and paired
              server-tool blocks from this refusal — which also authorizes that
              appended turn as an assistant-prefill continuation on models that otherwise
              disallow prefill. A token minted mid-server-tool-loop whose partial content
              was continuable may only be redeemed the second way — if a same-body retry
              is rejected with a 400 saying the token must be redeemed by continuing the
              partial response, retry the second way instead. Either way: same workspace,
              same platform; a mismatch is a 400. Resending a token for an already-warm
              prefix is permitted but yields no additional credit.

              `null` when the refused model isn't eligible for a fallback credit.

            - `fallback_has_prefill_claim: boolean or null`

              Whether the accompanying `fallback_credit_token` may be redeemed with the
              appended-assistant retry form. Only set when `fallback_credit_token` is
              present.

              `true`: retry by resending the same request body plus one appended
              `assistant` message whose content is this response's `content` with any
              trailing whitespace stripped from the final text block and unpaired
              `tool_use` blocks omitted (the same appended-turn shape described on
              `fallback_credit_token`), with the token attached. `false`: retry by
              resending the original request body unchanged, with the token attached —
              the appended-assistant form is not available for this refusal (no
              continuable partial content, or the request uses `output_format` or a
              `tool_choice` that forces tool use). One exception: when the request used
              `output_format` or a forced `tool_choice` and the refusal arrived after
              server tools (including MCP connector tools) had already executed, the
              token may not be redeemable by either retry form; if the exact-body retry
              is then rejected with a 400 saying the token must be redeemed by
              continuing the partial response, discard the token and retry without it.

              Advisory: if an appended-assistant retry is rejected with a 400 despite
              `true`, fall back to resending the original request body with the token.

            - `recommended_model: string or null`

              The server's suggested retry target for this refusal. Populated when a fallback attempt could not be made (the fallback model's rate limit was exhausted, or it was overloaded); names the fallback model the caller can retry directly. Null otherwise.

            - `resumption: BetaRefusalStopDetailsResumption or null`

              Whether another model can take over the turn with a token. `null` when the request does not enable `resumption`. When it is set, `fallback_credit_token` and `fallback_has_prefill_claim` are `null`.

              - `BetaResumptionAvailableOnOtherModel object`

                This refusal has a token for another model.

                - `type: "available_on_other_model"`

                  default: available_on_other_model

                - `token: string`

                  Opaque token that lets another model take over the turn. Send the request again with `model` set to a permitted fallback target of the model that refused, without `fallbacks`, and with `resumption` set to `{"type": "enabled", "token": "..."}`, using this value as the token. To continue the turn, end `messages` in all of the complete blocks of the turn. To start again, send none of them. The token expires 5 minutes after the refusal.

              - `BetaResumptionUnavailable object`

                This stop has no token.

                - `type: "unavailable"`

                  default: unavailable

          - `BetaPauseStopDetails object`

            The server paused the turn. The caller continues it by sending the request again with the response's content at the end of `messages` in an `assistant` message. That request also sends the token, or disables `resumption`.

            - `type: "pause_turn"`

              default: pause_turn

            - `resumption: BetaStopDetailsResumption`

              Whether this stop has a token.

              - `BetaResumptionAvailable object`

                This stop has a token.

                - `type: "available"`

                  default: available

                - `token: string`

                  Opaque token that continues the turn. Send the request again with the response's content at the end of `messages` in an `assistant` message, and `resumption` set to `{"type": "enabled", "token": "..."}`, using this value as the token.

                  Store the token and send it back unchanged, within 24 hours. It can be far larger than the rest of the response, and its size and encoding can change.

              - `BetaResumptionUnavailable object`

                This stop has no token.

          - `BetaMaxTokensStopDetails object`

            The response reached `max_tokens`.

            - `type: "max_tokens"`

              default: max_tokens

            - `resumption: BetaStopDetailsResumption`

              Whether this stop has a token.

          - `BetaServerTimeoutStopDetails object`

            The response reached the server timeout.

            - `type: "server_timeout"`

              default: server_timeout

            - `resumption: BetaStopDetailsResumption`

              Whether this stop has a token.

          - `BetaEndTurnStopDetails object`

            The model reached a natural stopping point.

            - `type: "end_turn"`

              default: end_turn

          - `BetaToolUseStopDetails object`

            The model called one or more tools.

            - `type: "tool_use"`

              default: tool_use

          - `BetaStopSequenceStopDetails object`

            The model wrote a stop sequence.

            - `type: "stop_sequence"`

              default: stop_sequence

          - `BetaCompactionStopDetails object`

            The server compacted the conversation.

            - `type: "compaction"`

              default: compaction

          - `BetaModelContextWindowExceededStopDetails object`

            The turn filled the model's context window.

            - `type: "model_context_window_exceeded"`

              default: model_context_window_exceeded

          - `BetaSchemaEnforcementFailedStopDetails object`

            The model's output didn't match your schema.

            - `type: "schema_enforcement_failed"`

              default: schema_enforcement_failed

        - `stop_reason: BetaStopReason or null`

          The reason the response stopped.

          Possible values:

          * `"end_turn"`: The model reached a natural stopping point.
          * `"max_tokens"`: The response reached your `max_tokens` limit or the model's maximum.
          * `"stop_sequence"`: The model generated one of your `stop_sequences`.
          * `"tool_use"`: The model called one or more tools.
          * `"pause_turn"`: The API paused a long-running turn. To continue, send the response back as-is in another request.
          * `"refusal"`: Streaming classifiers intervened to handle a possible policy violation.
          * `"model_context_window_exceeded"`: The model reached its context window limit.
          * `"schema_enforcement_failed"`: The model's output didn't match the schema of your output format or strict tool. Discard the response, and don't run its tool calls.

          This value is null only in the `message_start` event of a streaming response.

          - `"end_turn"`

          - `"max_tokens"`

          - `"stop_sequence"`

          - `"tool_use"`

          - `"pause_turn"`

          - `"server_timeout"`

          - `"compaction"`

          - `"refusal"`

          - `"model_context_window_exceeded"`

          - `"schema_enforcement_failed"`

        - `stop_sequence: string or null`

          Which custom stop sequence was generated, if any.

          This value will be a non-null string if one of your custom stop sequences was generated.

        - `usage: BetaUsage`

          Billing and rate-limit usage.

          Anthropic's API bills and rate-limits by token counts, as tokens represent the underlying cost to our systems.

          Under the hood, the API transforms requests into a format suitable for the model. The model's output then goes through a parsing stage before becoming an API response. As a result, the token counts in `usage` will not match one-to-one with the exact visible content of an API request or response.

          For example, `output_tokens` will be non-zero, even for an empty string response from Claude.

          Total input tokens in a request is the summation of `input_tokens`, `cache_creation_input_tokens`, and `cache_read_input_tokens`.

          - `cache_creation: BetaCacheCreation or null`

            Breakdown of cached tokens by TTL

            - `ephemeral_1h_input_tokens: number`

              The number of input tokens used to create the 1 hour cache entry.

              default: 0, minimum: 0

            - `ephemeral_5m_input_tokens: number`

              The number of input tokens used to create the 5 minute cache entry.

              default: 0, minimum: 0

          - `cache_creation_input_tokens: number or null`

            The number of input tokens used to create the cache entry.

            minimum: 0

          - `cache_read_input_tokens: number or null`

            The number of input tokens read from the cache.

            minimum: 0

          - `fallback_credit: BetaFallbackCreditUsage or null`

            Outcome of the `fallback_credit_token` presented on this request.

            Present on every response to a non-batch request that carried a
            `fallback_credit_token`, in either redemption mode; absent otherwise (batch
            items accept and ignore the token and carry no outcome object).

            - `status: BetaFallbackCreditRedeemed or BetaFallbackCreditNotApplied`

              Whether the fallback-credit reprice was applied to this response's billing.

              A union discriminated on `type`. `redeemed`: the retry is billed as if
              the conversation had been on the retry model all along — including when the
              resulting shift is zero because there was nothing to move. `not_applied`:
              no reprice was applied; the arm's `reason` says why.

              - `BetaFallbackCreditRedeemed object`

                The reprice was applied: the retry is billed as if the conversation
                had been on the retry model all along.

                - `type: "redeemed"`

                  default: redeemed

              - `BetaFallbackCreditNotApplied object`

                No reprice was applied; `reason` says why.

                - `type: "not_applied"`

                  default: not_applied

                - `reason: "body_mismatch" or "continuation_excluded" or "continuation_only" or 9 more`

                  Why the reprice was not applied.

                  A closed enum; additions to the redemption-check vocabulary arrive as
                  deliberate schema updates.

                  - `"body_mismatch"`

                  - `"continuation_excluded"`

                  - `"continuation_only"`

                  - `"expired"`

                  - `"invalid_target_model"`

                  - `"not_enabled"`

                  - `"reprice_unavailable"`

                  - `"temporarily_unavailable"`

                  - `"variant_fields_present"`

                  - `"wrong_organization"`

                  - `"wrong_platform"`

                  - `"wrong_workspace"`

                - `remove_to_redeem: optional array of string or null`

                  Request fields to remove before retrying, so the retry can redeem this
                  token.

                  Present exactly when `reason` is `variant_fields_present` — never null,
                  never an empty array; absent otherwise. Fields are named only from your own request, and only after
                  the sealed variant hash matched. A served best-effort retry has already
                  been billed at normal price; nothing redeems retroactively, but a corrected
                  re-send inside the token's five-minute window can still redeem.

          - `inference_geo: string or null`

            The geographic region where inference was performed for this request.

          - `input_tokens: number`

            The number of input tokens which were used.

            minimum: 0

          - `iterations: BetaIterationsUsage or null`

            Per-iteration token usage breakdown.

            Each entry represents one sampling iteration, with its own input/output token counts and cache statistics, discriminated by `type`. For `message` entries (model sampling iterations, such as the turns of a server-side tool use loop), this allows you to:

            - Calculate the context window size from the last `message` entry
            - Understand token accumulation across server-side tool use loops

            A `compaction` entry reports the token usage of the compaction operation itself — the server-side request that summarizes the context being closed — NOT the size of the context that was compacted away, and its token counts can be much smaller than that closed context (for example, a compaction that closes a ~200k-token context can report only a few thousand tokens). Do not derive the context window size from a `compaction` entry, even when it is the last entry. A `compaction` entry's tokens are not included in the top-level `usage` fields. When an input-token trigger is in effect (the default — 150,000 tokens unless configured otherwise), each `compaction` entry closes a context that had reached at least that threshold, though the context can exceed it by the final iteration's output and tool results.

            - `BetaMessageIterationUsage object`

              Token usage for a sampling iteration.

              - `type: "message"`

                Usage for a sampling iteration

                default: message

              - `cache_creation: BetaCacheCreation or null`

                Breakdown of cached tokens by TTL

              - `cache_creation_input_tokens: number`

                The number of input tokens used to create the cache entry.

                default: 0, minimum: 0

              - `cache_read_input_tokens: number`

                The number of input tokens read from the cache.

                default: 0, minimum: 0

              - `input_tokens: number`

                The number of input tokens which were used.

                minimum: 0

              - `model: Model or null`

                The model that will complete your prompt.

                See [models](https://docs.anthropic.com/en/docs/models-overview) for additional details and options.

              - `output_tokens: number`

                The number of output tokens which were used.

                minimum: 0

            - `BetaCompactionIterationUsage object`

              Token usage for a compaction iteration.

              - `type: "compaction"`

                Usage for a compaction iteration

                default: compaction

              - `cache_creation: BetaCacheCreation or null`

                Breakdown of cached tokens by TTL

              - `cache_creation_input_tokens: number`

                The number of input tokens used to create the cache entry.

                default: 0, minimum: 0

              - `cache_read_input_tokens: number`

                The number of input tokens read from the cache.

                default: 0, minimum: 0

              - `input_tokens: number`

                The number of input tokens which were used.

                minimum: 0

              - `output_tokens: number`

                The number of output tokens which were used.

                minimum: 0

            - `BetaAdvisorMessageIterationUsage object`

              Token usage for an advisor sub-inference iteration.

              - `type: "advisor_message"`

                Usage for an advisor sub-inference iteration

                default: advisor_message

              - `cache_creation: BetaCacheCreation or null`

                Breakdown of cached tokens by TTL

              - `cache_creation_input_tokens: number`

                The number of input tokens used to create the cache entry.

                default: 0, minimum: 0

              - `cache_read_input_tokens: number`

                The number of input tokens read from the cache.

                default: 0, minimum: 0

              - `input_tokens: number`

                The number of input tokens which were used.

                minimum: 0

              - `model: Model`

                The model that will complete your prompt.

                See [models](https://docs.anthropic.com/en/docs/models-overview) for additional details and options.

              - `output_tokens: number`

                The number of output tokens which were used.

                minimum: 0

            - `BetaFallbackMessageIterationUsage object`

              Token usage for the fallback-model attempt of a server-side fallback request.

              The terminal entry of a fallback-served turn: when a fallback hop's
              output is the returned message, the entry for the iteration that
              completed it carries this type in place of `message`. A declined hop
              and the serving hop's earlier tool-loop iterations produce `message`
              entries. Whether a fallback model served the response is signalled by
              the presence of this entry in `usage.iterations`.

              - `type: "fallback_message"`

                Usage for the fallback-model attempt that served the response

                default: fallback_message

              - `cache_creation: BetaCacheCreation or null`

                Breakdown of cached tokens by TTL

              - `cache_creation_input_tokens: number`

                The number of input tokens used to create the cache entry.

                default: 0, minimum: 0

              - `cache_read_input_tokens: number`

                The number of input tokens read from the cache.

                default: 0, minimum: 0

              - `input_tokens: number`

                The number of input tokens which were used.

                minimum: 0

              - `model: Model`

                The model that will complete your prompt.

                See [models](https://docs.anthropic.com/en/docs/models-overview) for additional details and options.

              - `output_tokens: number`

                The number of output tokens which were used.

                minimum: 0

          - `output_tokens: number`

            The number of output tokens which were used.

            minimum: 0

          - `output_tokens_details: BetaOutputTokensDetails or null`

            Breakdown of output tokens by category.

            `output_tokens` remains the inclusive, authoritative total used for billing.
            This object provides a read-only decomposition for observability — for example,
            how many of the billed output tokens were spent on internal reasoning that may
            have been summarized before being returned to you.

            - `thinking_tokens: number`

              Number of output tokens the model generated as internal reasoning, including
              the thinking-block delimiter tokens.

              Reflects the raw reasoning the model produced, not the (possibly shorter)
              summarized thinking text returned in the response body. It may differ from the model's exact
              generation count by a small number of tokens. Always ≤ `output_tokens`;
              `output_tokens - thinking_tokens` approximates the non-reasoning output.

              default: 0, minimum: 0

          - `server_tool_use: BetaServerToolUsage or null`

            The number of server tool requests.

            - `web_fetch_requests: number`

              The number of web fetch tool requests.

              default: 0, minimum: 0

            - `web_search_requests: number`

              The number of web search tool requests.

              default: 0, minimum: 0

          - `service_tier: "standard" or "priority" or "batch" or null`

            If the request used the priority, standard, or batch tier.

            - `"standard"`

            - `"priority"`

            - `"batch"`

          - `speed: "standard" or "fast" or null`

            The inference speed mode used for this request.

            - `"standard"`

            - `"fast"`

        - `incomplete_content: optional array of BetaIncompleteContentBlock`

          The block that was left out of `content` because the response stopped before the block finished. `[]` when no block was left out or the block is not shown, and in `message_start`: a streaming client builds the list from the block that closes with `incomplete: true`. Do not send an item back in a request.

          - `BetaIncompleteTextBlock object`

            - `type: "incomplete_text"`

              default: incomplete_text

            - `citations: array of BetaTextCitation or null`

              - `BetaCitationCharLocation object`

              - `BetaCitationPageLocation object`

              - `BetaCitationContentBlockLocation object`

              - `BetaCitationsWebSearchResultLocation object`

              - `BetaCitationSearchResultLocation object`

            - `text: string`

          - `BetaIncompleteThinkingBlock object`

            - `type: "incomplete_thinking"`

              default: incomplete_thinking

            - `thinking: string`

          - `BetaIncompleteToolUseBlock object`

            - `type: "incomplete_tool_use"`

              default: incomplete_tool_use

            - `name: string`

            - `partial_json: string`

              The input so far. It can be empty, and it can be invalid JSON.

            - `tool_use_id: string`

            - `toolset_name: string or null`

            - `caller: optional BetaToolUseCaller`

              Which party invoked the tool call: the model directly, or a server tool on its behalf.

              - `BetaDirectCaller object`

                Tool invocation directly from the model.

              - `BetaServerToolCaller object`

                Tool invocation generated by a server-side tool.

              - `BetaServerToolCaller20260120 object`

          - `BetaIncompleteServerToolUseBlock object`

            - `type: "incomplete_server_tool_use"`

              default: incomplete_server_tool_use

            - `name: string`

            - `partial_json: string`

              The input so far. It can be empty, and it can be invalid JSON.

            - `tool_use_id: string`

            - `caller: optional BetaToolUseCaller`

              Which party invoked the tool call: the model directly, or a server tool on its behalf.

          - `BetaIncompleteMCPToolUseBlock object`

            - `type: "incomplete_mcp_tool_use"`

              default: incomplete_mcp_tool_use

            - `name: string`

            - `partial_json: string`

              The input so far. It can be empty, and it can be invalid JSON.

            - `server_name: string`

            - `tool_use_id: string`

        - `input_transformations: optional array of BetaInputTransformation or null`

          Changes the API made to the request's input before showing it to the model,
          and blocks that failed a binding check but were left unchanged: one entry per
          block, in request order. Two entry types today. `thinking_dropped` — a
          `thinking`, `redacted_thinking` or `connector_text` block from the request's
          `messages` that was removed from the prompt instead of being shown to the
          model because it failed a binding check. `thinking_mismatch_allowed` — a
          `thinking` or `redacted_thinking` block that failed the conversation check
          (the conversation before it differs from the one it was created in, or it
          carries no record of one on a model that requires it) and was shown to the
          model all the same, because that check is not enforced for this request.
          More entry types may be added over time; ignore types you do not recognize.

          Requires `anthropic-beta: thinking-binding-controls-2026-08-01`. With this
          header, models that support extended thinking always return this array, even
          if it's empty (`[]`). Without the header, the API can still remove blocks but
          won't report them. Removed blocks don't count toward `usage.input_tokens`;
          blocks left in place do. When streaming, the array arrives in `message_start`.
          If a `message_delta` event sends the array again, use the last copy. After a
          mid-stream server-side model fallback, that copy lists the entries for the
          model that served the response.

          - `BetaThinkingDroppedInputTransformation object`

            - `type: "thinking_dropped"`

              Always `thinking_dropped` for this entry type.

              default: thinking_dropped

            - `path: string`

              Where the removed block was in your request, as `messages.{i}.content.{j}`:
              `i` indexes the `messages` array you sent and `j` that message's `content`
              array — the same form error messages use.

            - `reason: "model_binding_mismatch" or "prefix_binding_mismatch" or "organization_binding_mismatch" or "end_user_binding_mismatch"`

              Which binding check removed the block: `model_binding_mismatch` — it was
              created by a model whose reasoning the requested model may not read;
              `prefix_binding_mismatch` — the conversation before it differs from the
              conversation it was created in (the rest of that turn's consecutive thinking
              blocks are removed with it, each with this reason);
              `organization_binding_mismatch` — it was created under a different
              organization (an Anthropic organization, AWS account or Google Cloud project)
              and this organization is not one of its additional organizations;
              `end_user_binding_mismatch` — it was created for a different end user, or
              was removed by the consumer-organization binding. A block that would fail
              several checks reports one reason, in this order of precedence:
              `organization_binding_mismatch`, `end_user_binding_mismatch`,
              `model_binding_mismatch`, `prefix_binding_mismatch`.

              - `"model_binding_mismatch"`

              - `"prefix_binding_mismatch"`

              - `"organization_binding_mismatch"`

              - `"end_user_binding_mismatch"`

          - `BetaThinkingMismatchAllowedInputTransformation object`

            - `type: "thinking_mismatch_allowed"`

              Always `thinking_mismatch_allowed` for this entry type.

              default: thinking_mismatch_allowed

            - `path: string`

              Where the block is in your request, as `messages.{i}.content.{j}`:
              `i` indexes the `messages` array you sent and `j` that message's `content`
              array — the same form error messages use.

            - `reason: "model_binding_mismatch" or "prefix_binding_mismatch" or "organization_binding_mismatch" or "end_user_binding_mismatch"`

              Which binding check the block failed; the block was shown to the model all
              the same. Always `prefix_binding_mismatch` today — the conversation before
              the block differs from the conversation it was created in, or the block
              carries no record of one on a model that requires it. Were the check
              enforced for this request, the block would have been removed or the request
              rejected (`thinking.block_binding.prefix_mismatch_behavior`). A removal also
              takes the rest of that turn's consecutive thinking blocks, whereas here each
              block is checked on its own, so `thinking_mismatch_allowed` entries are a
              lower bound on what enforcement would remove.

              - `"model_binding_mismatch"`

              - `"prefix_binding_mismatch"`

              - `"organization_binding_mismatch"`

              - `"end_user_binding_mismatch"`

  - `content_unavailable_reason: BetaComplianceReviewContentUnavailableReason or null`

    Why `content` is null. Null when `content` is set. New types can appear, so accept a type that you don't know.

    - `BetaComplianceReviewContentNotCaptured object`

      No copy of the message was stored.

      - `type: "not_captured"`

    - `BetaComplianceReviewStoredCopyUnavailable object`

      A copy of the message was stored and can't be returned.

      - `type: "stored_copy_unavailable"`

  - `message_id: string`

    The ID of the message, such as `msg_...`.

  - `model: string or null`

    The model that the call named. Null when none was recorded.

### Beta Compliance Review Read Reason

- `BetaComplianceReviewReadReason = BetaComplianceReviewSafeguardsReason`

  Why a review item is readable.

  - `BetaComplianceReviewSafeguardsReason object`

    Anthropic flagged the item for your organization to review.

    - `type: "safeguards_review"`

### Beta Compliance Review Safeguards Reason

- `BetaComplianceReviewSafeguardsReason object`

  Anthropic flagged the item for your organization to review.

  - `type: "safeguards_review"`

### Beta Compliance Review Service Account Actor

- `BetaComplianceReviewServiceAccountActor object`

  A service account.

  - `type: "service_account_actor"`

  - `service_account_id: string`

    The ID of the service account (`svac_...`).

### Beta Compliance Review Stored Copy Unavailable

- `BetaComplianceReviewStoredCopyUnavailable object`

  A copy of the message was stored and can't be returned.

  - `type: "stored_copy_unavailable"`

### Beta Compliance Review User Actor

- `BetaComplianceReviewUserActor object`

  A user: the signed-in user who sent the message, the user that the sending API key is linked to, or the creator of a key in a Claude Code Workspace.

  - `type: "user_actor"`

  - `email_address: string or null`

    The user's email address. Set only for a current member of an organization that the API key can read.

  - `user_id: string`

    The ID of the user (`user_...`).