---
title: List Academy Enrollments
url: https://platform.claude.com/docs/en/api/beta/organization/academy/enrollments/list
---

# List Academy Enrollments

**GET** `/v1/organizations/academy/enrollments`

List the Academy Enrollments of the organization's members. Each one shows a member's progress in one Claude Academy course.

The list includes only current members' enrollments that count toward the organization. An enrollment usually counts toward the organization that the member was signed in to when they enrolled. An enrollment can leave the list without notice, such as when a member leaves the organization or deletes their Claude Academy data.

**Accepted credentials:** an Admin API key with the `read:academy` scope.

This endpoint is available to Claude Enterprise organizations only. It is not available to Claude Platform (Claude Console) organizations, or to organizations with HIPAA readiness enabled.

## Query parameters

- `limit: optional number`

  Number of items to return per page.

  Defaults to `20`. Ranges from `1` to `1000`.

  default: 20, minimum: 1, maximum: 1000

- `order: optional "asc" or "desc"`

  Sort direction. Defaults to `desc`, newest first.

  default: desc

  - `"asc"`

  - `"desc"`

- `order_by: optional "created_at" or "updated_at"`

  Timestamp field to sort by. Defaults to `created_at`. Enrollments with the same timestamp are sorted by `id`.

  default: created_at

  - `"created_at"`

  - `"updated_at"`

- `page: optional string`

  Optionally set to the `next_page` token from the previous response.

  minLength: 1, maxLength: 1024

- `"updated_at[gt]": optional string`

  Filter by `updated_at`, as an RFC 3339 timestamp. Set `order_by=updated_at` too. You can combine [gte], [gt], [lte] and [lt]. [gte] and [gt] also return enrollments updated slightly before the timestamp.

  format: date-time

- `"updated_at[gte]": optional string`

  Filter by `updated_at`, as an RFC 3339 timestamp. Set `order_by=updated_at` too. You can combine [gte], [gt], [lte] and [lt]. [gte] and [gt] also return enrollments updated slightly before the timestamp.

  format: date-time

- `"updated_at[lt]": optional string`

  Filter by `updated_at`, as an RFC 3339 timestamp. Set `order_by=updated_at` too. You can combine [gte], [gt], [lte] and [lt]. [gte] and [gt] also return enrollments updated slightly before the timestamp.

  format: date-time

- `"updated_at[lte]": optional string`

  Filter by `updated_at`, as an RFC 3339 timestamp. Set `order_by=updated_at` too. You can combine [gte], [gt], [lte] and [lt]. [gte] and [gt] also return enrollments updated slightly before the timestamp.

  format: date-time

## Headers

- `"anthropic-version": optional string`

  The version of the Claude API you want to use.

  Read more about versioning and our version history [here](https://platform.claude.com/docs/en/api/versioning?sdk=http).

- `"anthropic-beta": optional array of AnthropicBeta`

  Optional header to specify the beta version(s) you want to use.

  - `string`

  - `"computer-use-2024-10-22"`

  - `"computer-use-2025-01-24"`

  - `"output-128k-2025-02-19"`

  - `"mcp-client-2025-04-04"`

  - `"mcp-client-2025-11-20"`

  - `"dev-full-thinking-2025-05-14"`

  - `"interleaved-thinking-2025-05-14"`

  - `"code-execution-2025-05-22"`

  - `"context-1m-2025-08-07"`

  - `"context-management-2025-06-27"`

  - `"model-context-window-exceeded-2025-08-26"`

  - `"fast-mode-2026-02-01"`

  - `"output-300k-2026-03-24"`

  - `"user-profiles-2026-03-24"`

  - `"user-profiles-2026-08-18"`

  - `"user-profiles-2026-09-04"`

  - `"advisor-tool-2026-03-01"`

  - `"managed-agents-2026-04-01"`

  - `"dreaming-2026-04-21"`

  - `"thinking-token-count-2026-05-13"`

  - `"server-side-fallback-2026-06-01"`

  - `"server-side-fallback-2026-07-01"`

  - `"fallback-credit-2026-06-01"`

  - `"fallback-credit-2026-07-01"`

  - `"agent-memory-2026-07-22"`

  - `"mid-conversation-tool-changes-2026-07-01"`

  - `"compact-2026-01-12"`

  - `"computer-use-2025-11-24"`

  - `"mcp-tunnels-2026-06-22"`

  - `"structured-outputs-2025-11-13"`

  - `"task-budgets-2026-03-13"`

  - `"thinking-display-updates-2026-08-18"`

  - `"mid-conversation-output-config-2026-07-01"`

  - `"thinking-binding-controls-2026-08-01"`

  - `"mid-conversation-system-clear-at-2026-08-21"`

  - `"compact-2026-09-04"`

  - `"inline-tools-2026-09-15"`

  - `"mcp-client-2026-09-15"`

  - `"ce-plugins-2026-09-01"`

  - `"spend-limit-reads-2026-09-26"`

  - `"telemetry-destinations-2026-08-11"`

  - `"webhooks-2026-10-07"`

  - `"admin-user-sign-out-2026-10-08"`

  - `"message-threads-2026-08-12"`

  - `"analytics-usage-cost-2026-08-24"`

  - `"experimental-claude-tag-2026-10-21"`

  - `"admin-ip-allowlist-2026-10-22"`

  - `"ce-claude-code-managed-settings-2026-10-06"`

  - `"ce-connectors-2026-09-16"`

  - `"ce-project-tags-2026-10-09"`

  - `"efs-2026-10-01"`

  - `"google-managed-data-controls-2026-09-01"`

  - `"mcp-client-2026-11-21"`

  - `"platform-efs-attestation-2026-11-05"`

  - `"resumption-2026-10-08"`

  - `"thinking-display-titles-2026-12-01"`

  - `"user-profiles-billing-2026-10-01"`

## Returns

- `data: array of BetaAcademyEnrollment`

  - `type: "academy_enrollment"`

    default: academy_enrollment

  - `id: string`

    Tagged ID of the enrollment (`acen_` prefix).

  - `actor: BetaAcademyEnrollmentActor`

    The member whose enrollment this is. Check `type` before reading the other fields, because other types can be added.

    - `BetaAcademyEnrollmentUserActor object`

      The member whose enrollment this is.

      - `type: "user_actor"`

        default: user_actor

      - `email_address: string or null`

        The member's email address; null if they have no verified one.

      - `user_id: string`

        Tagged ID of the user (`user_` prefix).

  - `badge_issued_at: string or null`

    RFC 3339 timestamp of when the member's badge for the course was issued; null while the member has no badge.

    format: date-time

  - `course_id: string`

    ID of the course (`acco_` prefix).

  - `course_title: string or null`

    The course's current title, in English; null when the course is no longer offered to the organization.

  - `created_at: string`

    RFC 3339 timestamp of when the member first enrolled.

    format: date-time

  - `status: BetaAcademyEnrollmentStatus`

    How far the member got. Treat a `type` that you do not recognize as not completed.

    - `BetaAcademyEnrollmentEnrolledStatus object`

      The member has enrolled.

      - `type: "enrolled"`

        default: enrolled

    - `BetaAcademyEnrollmentInProgressStatus object`

      The member has started a lesson.

      - `type: "in_progress"`

        default: in_progress

    - `BetaAcademyEnrollmentCompletedStatus object`

      The member has completed the course.

      - `type: "completed"`

        default: completed

      - `completed_at: string or null`

        RFC 3339 timestamp of when the member completed the course; null when the date is not known.

        format: date-time

    - `BetaAcademyEnrollmentWithdrawnStatus object`

      The member has withdrawn from the course.

      - `type: "withdrawn"`

        default: withdrawn

  - `updated_at: string`

    RFC 3339 timestamp of the latest of: when Claude Academy recorded the enrollment, the last change to `status` or `badge_issued_at`, and when the member moved the enrollment to this organization.

    format: date-time

- `next_page: string or null`

  Token to provide in as `page` in the subsequent request to retrieve the next page of data.

## Example

```bash
curl https://api.anthropic.com/v1/organizations/academy/enrollments \
    -H 'anthropic-version: 2026-10-21' \
    -H "Authorization: Bearer $ANTHROPIC_API_KEY"
```

### Response (200)

```json
{
  "data": [
    {
      "id": "acen_01HXYZABCDEFGH",
      "actor": {
        "email_address": "user@example.com",
        "type": "user_actor",
        "user_id": "user_01WxYzAbCdEfGhJkMnPqRsTu"
      },
      "badge_issued_at": "2026-12-08T18:04:10Z",
      "course_id": "acco_tk9do23ky8ac",
      "course_title": "Claude Code 101",
      "created_at": "2026-12-03T16:20:00Z",
      "status": {
        "type": "enrolled"
      },
      "type": "academy_enrollment",
      "updated_at": "2026-12-08T18:04:10Z"
    }
  ],
  "next_page": "next_page"
}
```