---
title: List Agent Versions (Amazon Bedrock)
url: https://platform.claude.com/docs/en/api/beta/bedrock/agents/versions/list
---

# List Agent Versions (Amazon Bedrock)

**GET** `/anthropic/v1/agents/{agent_id}/versions`

List Agent Versions

## Path parameters

- `agent_id: string`

  Agent ID to list versions for.

## Query parameters

- `limit: optional number`

  Maximum results per page. Default 20, maximum 100.

  format: int32, maximum: 100

- `page: optional string`

  Opaque pagination cursor.

## Headers

- `"anthropic-version": optional string`

  The version of the Claude API you want to use.

  Read more about versioning and our version history [here](https://platform.claude.com/docs/en/api/versioning?sdk=http).

- `"anthropic-beta": optional array of AnthropicBeta`

  This endpoint is in beta: requests must send `managed-agents-2026-04-01` in this header.

  - `string`

  - `"computer-use-2024-10-22"`

  - `"computer-use-2025-01-24"`

  - `"output-128k-2025-02-19"`

  - `"mcp-client-2025-04-04"`

  - `"mcp-client-2025-11-20"`

  - `"dev-full-thinking-2025-05-14"`

  - `"interleaved-thinking-2025-05-14"`

  - `"code-execution-2025-05-22"`

  - `"context-1m-2025-08-07"`

  - `"context-management-2025-06-27"`

  - `"model-context-window-exceeded-2025-08-26"`

  - `"fast-mode-2026-02-01"`

  - `"output-300k-2026-03-24"`

  - `"user-profiles-2026-03-24"`

  - `"user-profiles-2026-08-18"`

  - `"user-profiles-2026-09-04"`

  - `"advisor-tool-2026-03-01"`

  - `"managed-agents-2026-04-01"`

  - `"dreaming-2026-04-21"`

  - `"thinking-token-count-2026-05-13"`

  - `"server-side-fallback-2026-06-01"`

  - `"server-side-fallback-2026-07-01"`

  - `"fallback-credit-2026-06-01"`

  - `"fallback-credit-2026-07-01"`

  - `"agent-memory-2026-07-22"`

  - `"mid-conversation-tool-changes-2026-07-01"`

  - `"compact-2026-01-12"`

  - `"computer-use-2025-11-24"`

  - `"mcp-tunnels-2026-06-22"`

  - `"structured-outputs-2025-11-13"`

  - `"task-budgets-2026-03-13"`

  - `"thinking-display-updates-2026-08-18"`

  - `"mid-conversation-output-config-2026-07-01"`

  - `"thinking-binding-controls-2026-08-01"`

  - `"mid-conversation-system-clear-at-2026-08-21"`

  - `"compact-2026-09-04"`

  - `"inline-tools-2026-09-15"`

  - `"mcp-client-2026-09-15"`

  - `"ce-plugins-2026-09-01"`

  - `"spend-limit-reads-2026-09-26"`

  - `"telemetry-destinations-2026-08-11"`

  - `"webhooks-2026-10-07"`

  - `"admin-user-sign-out-2026-10-08"`

  - `"message-threads-2026-08-12"`

  - `"analytics-usage-cost-2026-08-24"`

  - `"experimental-claude-tag-2026-10-21"`

  - `"admin-ip-allowlist-2026-10-22"`

  - `"ce-claude-code-managed-settings-2026-10-06"`

  - `"ce-connectors-2026-09-16"`

  - `"ce-project-tags-2026-10-09"`

  - `"efs-2026-10-01"`

  - `"google-managed-data-controls-2026-09-01"`

  - `"mcp-client-2026-11-21"`

  - `"platform-efs-attestation-2026-11-05"`

  - `"resumption-2026-10-08"`

  - `"thinking-display-titles-2026-12-01"`

  - `"user-profiles-billing-2026-10-01"`

## Returns

- `data: array of BetaManagedAgentsBedrockAgentListItem`

  Agent versions.

  - `type: "agent"`

  - `id: string`

    Unique identifier of the agent.

    pattern: ^agent_(local_)?01[1-9A-HJ-NP-Za-km-z]{22}$

  - `archived_at: string or null`

    When the agent was archived. Null if not archived.

    format: date-time

  - `created_at: string`

    When version 1 was created. The same on every version.

    format: date-time

  - `model: BetaManagedAgentsBedrockAgentListItemModel`

    Model the agent uses. A list returns only the model's `id`.

    - `id: BetaManagedAgentsModel`

      The model that will power your agent.

      See [models](https://docs.anthropic.com/en/docs/models-overview) for additional details and options.

      - `"claude-opus-5-6"`

        Powerful intelligence for coding, knowledge work, and long-running agents

      - `"claude-sonnet-5-6"`

        Efficient model for coding and agents

      - `"claude-fable-5-2"`

        Built for the most ambitious work in coding, enterprise workflows, and the sciences

      - `"claude-haiku-5-5"`

        Fastest model for high-volume, real-time tasks

      - `"claude-sonnet-5-5"`

        Efficient model for coding and agents

      - `"claude-opus-5-5"`

        Powerful intelligence for coding, knowledge work, and long-running agents

      - `"claude-fable-5-1"`

        Frontier intelligence for ambitious tasks across coding, scientific discovery, and enterprise workflows

      - `"claude-sonnet-5"`

        Efficient model for coding and agents

      - `"claude-fable-5"`

        Next generation of intelligence for the hardest knowledge work and coding problems

      - `"claude-opus-5"`

        Powerful intelligence for long-running agents and coding

      - `"claude-opus-4-8"`

        Powerful intelligence for long-running agents and coding

      - `"claude-opus-4-7"`

        Powerful intelligence for long-running agents and coding

      - `"claude-opus-4-6"`

        Powerful intelligence for long-running agents and coding

      - `"claude-sonnet-4-6"`

        Best combination of speed and intelligence

      - `"claude-haiku-4-5"`

      - `"claude-haiku-4-5-20251001"`

      - `"claude-opus-4-5"`

        **Deprecated**: Will reach end-of-life on January 22, 2027. Please migrate to claude-opus-5-5. Visit https://docs.anthropic.com/en/docs/resources/model-deprecations for more information.

        Powerful intelligence for long-running agents and coding

      - `"claude-opus-4-5-20251101"`

        **Deprecated**: Will reach end-of-life on January 22, 2027. Please migrate to claude-opus-5-5. Visit https://docs.anthropic.com/en/docs/resources/model-deprecations for more information.

        Powerful intelligence for long-running agents and coding

      - `string`

  - `name: string`

    Human-readable name of the agent.

  - `resource_arn: string or null`

    ARN of the agent itself, not of an IAM role. It never changes. Null for an agent that was created without one.

    maxLength: 512

  - `updated_at: string`

    When this version was written.

    format: date-time

  - `version: number`

    The version of the agent that this item shows. In the list of agents, it is the agent's current version. In the list of an agent's versions, each item shows a different version. Starts at 1 and increments when an update changes the agent.

    format: int32

- `next_page: optional string or null`

  Opaque cursor for the next page. Null or omitted when there are no more results.

  pattern: ^page_[A-Za-z0-9_-]+$

## Example

```bash
curl https://bedrock.$AWS_REGION.amazonaws.com/anthropic/v1/agents/$AGENT_ID/versions \
    -H 'anthropic-version: 2026-10-21' \
    -H 'anthropic-beta: managed-agents-2026-04-01' \
    --aws-sigv4 "aws:amz:$AWS_REGION:bedrock" \
    --user "$AWS_ACCESS_KEY_ID:$AWS_SECRET_ACCESS_KEY" \
    -H "x-amz-security-token: $AWS_SESSION_TOKEN"
```

### Response (200)

```json
{
  "data": [
    {
      "id": "agent_011CZkYpogX7uDKUyvBTophP",
      "archived_at": null,
      "created_at": "2026-03-15T10:00:00Z",
      "model": {
        "id": "us.anthropic.claude-sonnet-5-5"
      },
      "name": "My First Agent",
      "resource_arn": null,
      "type": "agent",
      "updated_at": "2026-03-15T10:00:00Z",
      "version": 1
    }
  ],
  "next_page": "page_N"
}
```