---
title: List Agent Versions
url: https://platform.claude.com/docs/en/api/beta/agents/versions/list
---

# List Agent Versions

See the [Amazon Bedrock version](/docs/en/api/http/beta/bedrock/agents/versions/list.md) of this page.

**GET** `/v1/agents/{agent_id}/versions`

List Agent Versions

## Path parameters

- `agent_id: string`

  Agent ID to list versions for.

## Query parameters

- `limit: optional number`

  Maximum results per page. Default 20, maximum 100.

  format: int32, maximum: 100

- `page: optional string`

  Opaque pagination cursor.

## Headers

- `"anthropic-version": optional string`

  The version of the Claude API you want to use.

  Read more about versioning and our version history [here](https://platform.claude.com/docs/en/api/versioning?sdk=http).

- `"anthropic-beta": optional array of AnthropicBeta`

  This endpoint is in beta: requests must send `managed-agents-2026-04-01` in this header.

  - `string`

  - `"computer-use-2024-10-22"`

  - `"computer-use-2025-01-24"`

  - `"output-128k-2025-02-19"`

  - `"mcp-client-2025-04-04"`

  - `"mcp-client-2025-11-20"`

  - `"dev-full-thinking-2025-05-14"`

  - `"interleaved-thinking-2025-05-14"`

  - `"code-execution-2025-05-22"`

  - `"context-1m-2025-08-07"`

  - `"context-management-2025-06-27"`

  - `"model-context-window-exceeded-2025-08-26"`

  - `"fast-mode-2026-02-01"`

  - `"output-300k-2026-03-24"`

  - `"user-profiles-2026-03-24"`

  - `"user-profiles-2026-08-18"`

  - `"user-profiles-2026-09-04"`

  - `"advisor-tool-2026-03-01"`

  - `"managed-agents-2026-04-01"`

  - `"dreaming-2026-04-21"`

  - `"thinking-token-count-2026-05-13"`

  - `"server-side-fallback-2026-06-01"`

  - `"server-side-fallback-2026-07-01"`

  - `"fallback-credit-2026-06-01"`

  - `"fallback-credit-2026-07-01"`

  - `"agent-memory-2026-07-22"`

  - `"mid-conversation-tool-changes-2026-07-01"`

  - `"compact-2026-01-12"`

  - `"computer-use-2025-11-24"`

  - `"mcp-tunnels-2026-06-22"`

  - `"structured-outputs-2025-11-13"`

  - `"task-budgets-2026-03-13"`

  - `"thinking-display-updates-2026-08-18"`

  - `"mid-conversation-output-config-2026-07-01"`

  - `"thinking-binding-controls-2026-08-01"`

  - `"mid-conversation-system-clear-at-2026-08-21"`

  - `"compact-2026-09-04"`

  - `"inline-tools-2026-09-15"`

  - `"mcp-client-2026-09-15"`

  - `"ce-plugins-2026-09-01"`

  - `"spend-limit-reads-2026-09-26"`

  - `"telemetry-destinations-2026-08-11"`

  - `"webhooks-2026-10-07"`

  - `"admin-user-sign-out-2026-10-08"`

  - `"message-threads-2026-08-12"`

  - `"analytics-usage-cost-2026-08-24"`

  - `"experimental-claude-tag-2026-10-21"`

  - `"admin-ip-allowlist-2026-10-22"`

  - `"ce-claude-code-managed-settings-2026-10-06"`

  - `"ce-connectors-2026-09-16"`

  - `"ce-project-tags-2026-10-09"`

  - `"efs-2026-10-01"`

  - `"google-managed-data-controls-2026-09-01"`

  - `"mcp-client-2026-11-21"`

  - `"platform-efs-attestation-2026-11-05"`

  - `"resumption-2026-10-08"`

  - `"thinking-display-titles-2026-12-01"`

  - `"user-profiles-billing-2026-10-01"`

- `"anthropic-workspace-id": optional string`

  Optional header to select the Workspace for this request. The value is a Workspace ID (for example, `wrkspc_011CZkZaBF1tNoB5wlCeusgy`).

  Only needed for credentials that can act on more than one Workspace. A credential that belongs to a specific Workspace may omit it; if sent, it must match that Workspace.

## Returns

- `data: array of BetaManagedAgentsAgent`

  Agent versions.

  - `type: "agent"`

  - `id: string`

  - `archived_at: string or null`

    When the agent was archived. Null if not archived.

    format: date-time

  - `created_at: string`

    A timestamp in RFC 3339 format

    format: date-time

  - `description: string or null`

  - `execution_identity: BetaManagedAgentsExecutionIdentity`

    Execution principal for runs of this agent. Always present; `{"type": "service_account"}` when runs carry no customer-named principal.

    - `BetaManagedAgentsAWSRoleExecutionIdentity object`

      An AWS IAM role principal as returned in API responses.

      - `type: "aws_role"`

      - `role_arn: string`

        The IAM role's ARN.

    - `BetaManagedAgentsServiceAccountExecutionIdentity object`

      The Anthropic-managed service account as returned in API responses.

      - `type: "service_account"`

  - `mcp_servers: array of BetaManagedAgentsMCPServerURLDefinition`

    - `type: "url"`

    - `name: string`

    - `url: string`

  - `metadata: map[string]`

  - `model: BetaManagedAgentsModelConfig`

    Model identifier and configuration.

    - `id: BetaManagedAgentsModel`

      The model that will power your agent.

      See [models](https://docs.anthropic.com/en/docs/models-overview) for additional details and options.

      - `"claude-opus-5-6"`

        Powerful intelligence for coding, knowledge work, and long-running agents

      - `"claude-sonnet-5-6"`

        Efficient model for coding and agents

      - `"claude-fable-5-2"`

        Built for the most ambitious work in coding, enterprise workflows, and the sciences

      - `"claude-haiku-5-5"`

        Fastest model for high-volume, real-time tasks

      - `"claude-sonnet-5-5"`

        Efficient model for coding and agents

      - `"claude-opus-5-5"`

        Powerful intelligence for coding, knowledge work, and long-running agents

      - `"claude-fable-5-1"`

        Frontier intelligence for ambitious tasks across coding, scientific discovery, and enterprise workflows

      - `"claude-sonnet-5"`

        Efficient model for coding and agents

      - `"claude-fable-5"`

        Next generation of intelligence for the hardest knowledge work and coding problems

      - `"claude-opus-5"`

        Powerful intelligence for long-running agents and coding

      - `"claude-opus-4-8"`

        Powerful intelligence for long-running agents and coding

      - `"claude-opus-4-7"`

        Powerful intelligence for long-running agents and coding

      - `"claude-opus-4-6"`

        Powerful intelligence for long-running agents and coding

      - `"claude-sonnet-4-6"`

        Best combination of speed and intelligence

      - `"claude-haiku-4-5"`

      - `"claude-haiku-4-5-20251001"`

      - `"claude-opus-4-5"`

        **Deprecated**: Will reach end-of-life on January 22, 2027. Please migrate to claude-opus-5-5. Visit https://docs.anthropic.com/en/docs/resources/model-deprecations for more information.

        Powerful intelligence for long-running agents and coding

      - `"claude-opus-4-5-20251101"`

        **Deprecated**: Will reach end-of-life on January 22, 2027. Please migrate to claude-opus-5-5. Visit https://docs.anthropic.com/en/docs/resources/model-deprecations for more information.

        Powerful intelligence for long-running agents and coding

      - `string`

    - `effort: optional BetaManagedAgentsEffortLow or BetaManagedAgentsEffortMedium or BetaManagedAgentsEffortHigh or 2 more`

      How hard Claude works on each inference call. One of `low`, `medium`, `high`, `xhigh`, `max`. Always present; resolved to the per-model default at save time when not supplied.

      - `BetaManagedAgentsEffortLow object`

        Low effort. Favors latency over reasoning depth.

        - `type: "low"`

      - `BetaManagedAgentsEffortMedium object`

        Medium effort. Balances latency and reasoning depth.

        - `type: "medium"`

      - `BetaManagedAgentsEffortHigh object`

        High effort. Favors reasoning depth.

        - `type: "high"`

      - `BetaManagedAgentsEffortXHigh object`

        Extra-high effort. Not all models accept this level.

        - `type: "xhigh"`

      - `BetaManagedAgentsEffortMax object`

        Maximum effort. Favors reasoning depth over latency.

        - `type: "max"`

    - `inference_geo: optional string`

      Geographic region for model inference. When unset, requests fall through to the workspace's default_inference_geo.

    - `speed: optional "standard" or "fast"`

      Inference speed mode. `fast` provides significantly faster output token generation at premium pricing. Defaults to `standard`. Not all models support `fast`; invalid combinations are rejected at create time.

      - `"standard"`

      - `"fast"`

  - `multiagent: BetaManagedAgentsMultiagent or null`

    Multiagent orchestration configuration. Null when the agent is single-threaded.

    - `BetaManagedAgentsMultiagentCoordinator object`

      Resolved coordinator topology with a concrete agent roster.

      - `type: "coordinator"`

      - `agents: array of BetaManagedAgentsAgentReference or BetaManagedAgentsAdvisor`

        Agents the coordinator may spawn as session threads, each resolved to a specific version.

        - `BetaManagedAgentsAgentReference object`

          A resolved agent reference with a concrete version.

          - `type: "agent"`

          - `id: string`

          - `version: number`

            format: int32

        - `BetaManagedAgentsAdvisor object`

          Platform advisor roster entry: a model the session's primary thread may consult mid-turn.

          - `type: "advisor"`

          - `model: string`

            The advisor model id.

    - `BetaManagedAgentsMultiagent20261001 object`

      Resolved multiagent configuration with three members, each enabled or disabled on its own.

      - `type: "multiagent_20261001"`

      - `advisor: BetaManagedAgentsMultiagentAdvisor`

        Whether the session's primary thread can consult an advisor model.

        - `BetaManagedAgentsMultiagentAdvisorEnabled object`

          The session's primary thread can consult `model` mid-turn.

          - `type: "enabled"`

          - `model: string`

            The advisor model id.

        - `BetaManagedAgentsMultiagentAdvisorDisabled object`

          The agent has no advisor.

          - `type: "disabled"`

      - `subagents: BetaManagedAgentsMultiagentSubagents`

        Whether the agent can spawn session threads.

        - `BetaManagedAgentsMultiagentSubagentsEnabled object`

          The agent can spawn session threads.

          - `type: "enabled"`

          - `inline_agents: BetaManagedAgentsMultiagentInlineAgents`

            Whether the agent can define inline agents, which are not saved, when it spawns session threads.

            - `BetaManagedAgentsMultiagentInlineAgentsEnabled object`

              The agent can define inline agents.

              - `type: "enabled"`

            - `BetaManagedAgentsMultiagentInlineAgentsDisabled object`

              The agent cannot define inline agents.

              - `type: "disabled"`

          - `predefined_agents: array of BetaManagedAgentsAgentReference`

            Predefined agents, which are saved agents that this agent can spawn as session threads, each resolved to a specific version.

            - `type: "agent"`

            - `id: string`

            - `version: number`

              format: int32

        - `BetaManagedAgentsMultiagentSubagentsDisabled object`

          The agent cannot spawn session threads.

          - `type: "disabled"`

      - `workflows: BetaManagedAgentsMultiagentWorkflows`

        Whether the agent can start workflow runs.

        - `BetaManagedAgentsMultiagentWorkflowsEnabled object`

          The agent can start workflow runs.

          - `type: "enabled"`

          - `inline_agents: BetaManagedAgentsMultiagentInlineAgents`

            Whether a run's plan can define inline agents, which are not saved.

          - `predefined_agents: array of BetaManagedAgentsAgentReference`

            Predefined agents, which are saved agents that a run's plan can use, each resolved to a specific version.

            - `type: "agent"`

            - `id: string`

            - `version: number`

              format: int32

        - `BetaManagedAgentsMultiagentWorkflowsDisabled object`

          The agent cannot start workflow runs.

          - `type: "disabled"`

  - `name: string`

  - `skills: array of BetaManagedAgentsAnthropicSkill or BetaManagedAgentsCustomSkill`

    - `BetaManagedAgentsAnthropicSkill object`

      A resolved Anthropic-managed skill.

      - `type: "anthropic"`

      - `skill_id: string`

      - `version: string`

    - `BetaManagedAgentsCustomSkill object`

      A resolved user-created custom skill.

      - `type: "custom"`

      - `skill_id: string`

      - `version: string`

  - `system: string or null`

  - `tools: array of BetaManagedAgentsAgentToolset20260401 or BetaManagedAgentsMCPToolset or BetaManagedAgentsCustomTool`

    - `BetaManagedAgentsAgentToolset20260401 object`

      - `type: "agent_toolset_20260401"`

      - `configs: array of BetaManagedAgentsAgentToolConfig`

        - `BetaManagedAgentsBashToolConfig object`

          Configuration for the bash tool.

          - `type: "bash"`

          - `enabled: boolean`

          - `name: "bash"`

          - `permission_policy: BetaManagedAgentsAlwaysAllowPolicy or BetaManagedAgentsAlwaysAskPolicy or BetaManagedAgentsAutoPolicy`

            Permission policy for tool execution.

            - `BetaManagedAgentsAlwaysAllowPolicy object`

              Tool calls are automatically approved without user confirmation.

              - `type: "always_allow"`

            - `BetaManagedAgentsAlwaysAskPolicy object`

              Tool calls require user confirmation before execution.

              - `type: "always_ask"`

            - `BetaManagedAgentsAutoPolicy object`

              The server decides each tool call individually: it judges, from the tool, its input, and the session content so far, whether the call is safe to execute or high-risk, and evaluates it to allow when judged safe and to deny when judged high-risk. A call the server cannot reach a judgement on evaluates to ask, or for some causes to deny, for example when the organization is out of credits or has reached a spend limit.

              - `type: "auto"`

        - `BetaManagedAgentsEditToolConfig object`

          Configuration for the edit tool.

          - `type: "edit"`

          - `enabled: boolean`

          - `name: "edit"`

          - `permission_policy: BetaManagedAgentsAlwaysAllowPolicy or BetaManagedAgentsAlwaysAskPolicy or BetaManagedAgentsAutoPolicy`

            Permission policy for tool execution.

            - `BetaManagedAgentsAlwaysAllowPolicy object`

              Tool calls are automatically approved without user confirmation.

            - `BetaManagedAgentsAlwaysAskPolicy object`

              Tool calls require user confirmation before execution.

            - `BetaManagedAgentsAutoPolicy object`

              The server decides each tool call individually: it judges, from the tool, its input, and the session content so far, whether the call is safe to execute or high-risk, and evaluates it to allow when judged safe and to deny when judged high-risk. A call the server cannot reach a judgement on evaluates to ask, or for some causes to deny, for example when the organization is out of credits or has reached a spend limit.

        - `BetaManagedAgentsReadToolConfig object`

          Configuration for the read tool.

          - `type: "read"`

          - `enabled: boolean`

          - `name: "read"`

          - `permission_policy: BetaManagedAgentsAlwaysAllowPolicy or BetaManagedAgentsAlwaysAskPolicy or BetaManagedAgentsAutoPolicy`

            Permission policy for tool execution.

            - `BetaManagedAgentsAlwaysAllowPolicy object`

              Tool calls are automatically approved without user confirmation.

            - `BetaManagedAgentsAlwaysAskPolicy object`

              Tool calls require user confirmation before execution.

            - `BetaManagedAgentsAutoPolicy object`

              The server decides each tool call individually: it judges, from the tool, its input, and the session content so far, whether the call is safe to execute or high-risk, and evaluates it to allow when judged safe and to deny when judged high-risk. A call the server cannot reach a judgement on evaluates to ask, or for some causes to deny, for example when the organization is out of credits or has reached a spend limit.

        - `BetaManagedAgentsWriteToolConfig object`

          Configuration for the write tool.

          - `type: "write"`

          - `enabled: boolean`

          - `name: "write"`

          - `permission_policy: BetaManagedAgentsAlwaysAllowPolicy or BetaManagedAgentsAlwaysAskPolicy or BetaManagedAgentsAutoPolicy`

            Permission policy for tool execution.

            - `BetaManagedAgentsAlwaysAllowPolicy object`

              Tool calls are automatically approved without user confirmation.

            - `BetaManagedAgentsAlwaysAskPolicy object`

              Tool calls require user confirmation before execution.

            - `BetaManagedAgentsAutoPolicy object`

              The server decides each tool call individually: it judges, from the tool, its input, and the session content so far, whether the call is safe to execute or high-risk, and evaluates it to allow when judged safe and to deny when judged high-risk. A call the server cannot reach a judgement on evaluates to ask, or for some causes to deny, for example when the organization is out of credits or has reached a spend limit.

        - `BetaManagedAgentsGlobToolConfig object`

          Configuration for the glob tool.

          - `type: "glob"`

          - `enabled: boolean`

          - `name: "glob"`

          - `permission_policy: BetaManagedAgentsAlwaysAllowPolicy or BetaManagedAgentsAlwaysAskPolicy or BetaManagedAgentsAutoPolicy`

            Permission policy for tool execution.

            - `BetaManagedAgentsAlwaysAllowPolicy object`

              Tool calls are automatically approved without user confirmation.

            - `BetaManagedAgentsAlwaysAskPolicy object`

              Tool calls require user confirmation before execution.

            - `BetaManagedAgentsAutoPolicy object`

              The server decides each tool call individually: it judges, from the tool, its input, and the session content so far, whether the call is safe to execute or high-risk, and evaluates it to allow when judged safe and to deny when judged high-risk. A call the server cannot reach a judgement on evaluates to ask, or for some causes to deny, for example when the organization is out of credits or has reached a spend limit.

        - `BetaManagedAgentsGrepToolConfig object`

          Configuration for the grep tool.

          - `type: "grep"`

          - `enabled: boolean`

          - `name: "grep"`

          - `permission_policy: BetaManagedAgentsAlwaysAllowPolicy or BetaManagedAgentsAlwaysAskPolicy or BetaManagedAgentsAutoPolicy`

            Permission policy for tool execution.

            - `BetaManagedAgentsAlwaysAllowPolicy object`

              Tool calls are automatically approved without user confirmation.

            - `BetaManagedAgentsAlwaysAskPolicy object`

              Tool calls require user confirmation before execution.

            - `BetaManagedAgentsAutoPolicy object`

              The server decides each tool call individually: it judges, from the tool, its input, and the session content so far, whether the call is safe to execute or high-risk, and evaluates it to allow when judged safe and to deny when judged high-risk. A call the server cannot reach a judgement on evaluates to ask, or for some causes to deny, for example when the organization is out of credits or has reached a spend limit.

        - `BetaManagedAgentsWebFetchToolConfig object`

          Configuration for the web_fetch tool.

          - `type: "web_fetch"`

          - `enabled: boolean`

          - `name: "web_fetch"`

          - `permission_policy: BetaManagedAgentsAlwaysAllowPolicy or BetaManagedAgentsAlwaysAskPolicy or BetaManagedAgentsAutoPolicy`

            Permission policy for tool execution.

            - `BetaManagedAgentsAlwaysAllowPolicy object`

              Tool calls are automatically approved without user confirmation.

            - `BetaManagedAgentsAlwaysAskPolicy object`

              Tool calls require user confirmation before execution.

            - `BetaManagedAgentsAutoPolicy object`

              The server decides each tool call individually: it judges, from the tool, its input, and the session content so far, whether the call is safe to execute or high-risk, and evaluates it to allow when judged safe and to deny when judged high-risk. A call the server cannot reach a judgement on evaluates to ask, or for some causes to deny, for example when the organization is out of credits or has reached a spend limit.

          - `url_sources: BetaManagedAgentsWebFetchURLSources or null`

            Which sources contribute URLs the tool may fetch, always in the object form. Null when not set, which allows every source.

            - `client_tool_results: BetaManagedAgentsWebFetchURLSourceToolFilter or null`

              Which custom tools' results contribute URLs that may be fetched. Null when not set, which allows every custom tool's results.

              - `BetaManagedAgentsWebFetchURLSourceAll object`

                Every URL from this source may be fetched. This is the default.

                - `type: "all"`

              - `BetaManagedAgentsWebFetchURLSourceNone object`

                This source contributes no URLs that may be fetched.

                - `type: "none"`

              - `BetaManagedAgentsWebFetchURLSourceOnly object`

                Only the named tools' results contribute URLs that may be fetched.

                - `type: "only"`

                - `tools: array of BetaManagedAgentsWebFetchURLSourceToolReference`

                  The tools whose results contribute. Between 1 and 128 entries, each with a different name. An empty list is rejected; use "none" to allow no tool's results.

                  - `type: "tool_reference"`

                    Must be "tool_reference".

                  - `name: string`

                    Name of the tool. Compared exactly, so upper and lower case letters are different.

                    minLength: 1, maxLength: 128

              - `BetaManagedAgentsWebFetchURLSourceExcept object`

                Every tool's results contribute URLs that may be fetched, except the named tools' results.

                - `type: "except"`

                - `tools: array of BetaManagedAgentsWebFetchURLSourceToolReference`

                  The tools whose results do not contribute. Between 1 and 128 entries, each with a different name. An empty list is rejected; use "all" to leave out no tool's results.

                  - `type: "tool_reference"`

                    Must be "tool_reference".

                  - `name: string`

                    Name of the tool. Compared exactly, so upper and lower case letters are different.

                    minLength: 1, maxLength: 128

            - `server_tool_results: BetaManagedAgentsWebFetchURLSourceToolFilter or null`

              Which of the web_search and web_fetch tools' results contribute URLs that may be fetched. Null when not set, which allows both.

            - `user_input: BetaManagedAgentsWebFetchURLSourceUserInput or null`

              Whether URLs in the text of user messages may be fetched. Null when not set, which allows them.

              - `BetaManagedAgentsWebFetchURLSourceAll object`

                Every URL from this source may be fetched. This is the default.

              - `BetaManagedAgentsWebFetchURLSourceNone object`

                This source contributes no URLs that may be fetched.

          - `allowed_domains: optional array of string`

          - `blocked_domains: optional array of string`

          - `max_content_tokens: optional number or null`

            format: int32

        - `BetaManagedAgentsWebSearchToolConfig object`

          Configuration for the web_search tool.

          - `type: "web_search"`

          - `enabled: boolean`

          - `name: "web_search"`

          - `permission_policy: BetaManagedAgentsAlwaysAllowPolicy or BetaManagedAgentsAlwaysAskPolicy or BetaManagedAgentsAutoPolicy`

            Permission policy for tool execution.

            - `BetaManagedAgentsAlwaysAllowPolicy object`

              Tool calls are automatically approved without user confirmation.

            - `BetaManagedAgentsAlwaysAskPolicy object`

              Tool calls require user confirmation before execution.

            - `BetaManagedAgentsAutoPolicy object`

              The server decides each tool call individually: it judges, from the tool, its input, and the session content so far, whether the call is safe to execute or high-risk, and evaluates it to allow when judged safe and to deny when judged high-risk. A call the server cannot reach a judgement on evaluates to ask, or for some causes to deny, for example when the organization is out of credits or has reached a spend limit.

          - `allowed_domains: optional array of string`

          - `blocked_domains: optional array of string`

          - `user_location: optional BetaManagedAgentsUserLocation or null`

            Approximate user location for search result localization.

            - `type: "approximate"`

              Location precision. Only "approximate" is supported.

            - `city: optional string or null`

              City name.

              minLength: 1, maxLength: 255

            - `country: optional string or null`

              Two-letter ISO 3166-1 country code, uppercase.

              pattern: ^[A-Z]{2}$

            - `region: optional string or null`

              Region or state name.

              minLength: 1, maxLength: 255

            - `timezone: optional string or null`

              IANA timezone identifier, e.g. "America/Los_Angeles".

              minLength: 1, maxLength: 255

      - `default_config: BetaManagedAgentsAgentToolsetDefaultConfig`

        Resolved default configuration for agent tools.

        - `enabled: boolean`

        - `permission_policy: BetaManagedAgentsAlwaysAllowPolicy or BetaManagedAgentsAlwaysAskPolicy or BetaManagedAgentsAutoPolicy`

          Permission policy for tool execution.

          - `BetaManagedAgentsAlwaysAllowPolicy object`

            Tool calls are automatically approved without user confirmation.

          - `BetaManagedAgentsAlwaysAskPolicy object`

            Tool calls require user confirmation before execution.

          - `BetaManagedAgentsAutoPolicy object`

            The server decides each tool call individually: it judges, from the tool, its input, and the session content so far, whether the call is safe to execute or high-risk, and evaluates it to allow when judged safe and to deny when judged high-risk. A call the server cannot reach a judgement on evaluates to ask, or for some causes to deny, for example when the organization is out of credits or has reached a spend limit.

    - `BetaManagedAgentsMCPToolset object`

      - `type: "mcp_toolset"`

      - `configs: array of BetaManagedAgentsMCPToolConfig`

        - `enabled: boolean`

        - `name: string`

        - `permission_policy: BetaManagedAgentsAlwaysAllowPolicy or BetaManagedAgentsAlwaysAskPolicy or BetaManagedAgentsAutoPolicy`

          Permission policy for tool execution.

          - `BetaManagedAgentsAlwaysAllowPolicy object`

            Tool calls are automatically approved without user confirmation.

          - `BetaManagedAgentsAlwaysAskPolicy object`

            Tool calls require user confirmation before execution.

          - `BetaManagedAgentsAutoPolicy object`

            The server decides each tool call individually: it judges, from the tool, its input, and the session content so far, whether the call is safe to execute or high-risk, and evaluates it to allow when judged safe and to deny when judged high-risk. A call the server cannot reach a judgement on evaluates to ask, or for some causes to deny, for example when the organization is out of credits or has reached a spend limit.

      - `default_config: BetaManagedAgentsMCPToolsetDefaultConfig`

        Resolved default configuration for all tools from an MCP server.

        - `enabled: boolean`

        - `permission_policy: BetaManagedAgentsAlwaysAllowPolicy or BetaManagedAgentsAlwaysAskPolicy or BetaManagedAgentsAutoPolicy`

          Permission policy for tool execution.

          - `BetaManagedAgentsAlwaysAllowPolicy object`

            Tool calls are automatically approved without user confirmation.

          - `BetaManagedAgentsAlwaysAskPolicy object`

            Tool calls require user confirmation before execution.

          - `BetaManagedAgentsAutoPolicy object`

            The server decides each tool call individually: it judges, from the tool, its input, and the session content so far, whether the call is safe to execute or high-risk, and evaluates it to allow when judged safe and to deny when judged high-risk. A call the server cannot reach a judgement on evaluates to ask, or for some causes to deny, for example when the organization is out of credits or has reached a spend limit.

      - `mcp_server_name: string`

    - `BetaManagedAgentsCustomTool object`

      A custom tool as returned in API responses.

      - `type: "custom"`

      - `description: string`

      - `input_schema: BetaManagedAgentsCustomToolInputSchema`

        JSON Schema for custom tool input parameters.

        - `type: "object"`

        - `properties: optional map[unknown] or null`

        - `required: optional array of string or null`

      - `name: string`

      - `permission_policy: optional BetaManagedAgentsAlwaysAllowPolicy or BetaManagedAgentsAlwaysAskPolicy or BetaManagedAgentsAutoPolicy`

        Permission policy for this tool. Can be absent when none was set, which means always_allow.

        - `BetaManagedAgentsAlwaysAllowPolicy object`

          Tool calls are automatically approved without user confirmation.

        - `BetaManagedAgentsAlwaysAskPolicy object`

          Tool calls require user confirmation before execution.

        - `BetaManagedAgentsAutoPolicy object`

          The server decides each tool call individually: it judges, from the tool, its input, and the session content so far, whether the call is safe to execute or high-risk, and evaluates it to allow when judged safe and to deny when judged high-risk. A call the server cannot reach a judgement on evaluates to ask, or for some causes to deny, for example when the organization is out of credits or has reached a spend limit.

  - `updated_at: string`

    A timestamp in RFC 3339 format

    format: date-time

  - `version: number`

    The agent's current version. Starts at 1 and increments when the agent is modified.

    format: int32

- `next_page: optional string or null`

  Opaque cursor for the next page. Null when no more results.

## Example

```bash
curl https://api.anthropic.com/v1/agents/$AGENT_ID/versions \
    -H 'anthropic-version: 2026-10-21' \
    -H 'anthropic-beta: managed-agents-2026-04-01' \
    -H "Authorization: Bearer $ANTHROPIC_API_KEY"
```

### Response (200)

```json
{
  "data": [
    {
      "id": "agent_011CZkYpogX7uDKUyvBTophP",
      "archived_at": null,
      "created_at": "2026-03-15T10:00:00Z",
      "description": "A general-purpose starter agent.",
      "execution_identity": {
        "type": "service_account"
      },
      "mcp_servers": [
        {
          "name": "example-mcp",
          "type": "url",
          "url": "https://example-server.modelcontextprotocol.io/sse"
        }
      ],
      "metadata": {
        "foo": "bar"
      },
      "model": {
        "id": "claude-opus-5-5",
        "effort": {
          "type": "low"
        },
        "inference_geo": "inference_geo",
        "speed": "standard"
      },
      "multiagent": null,
      "name": "My First Agent",
      "skills": [
        {
          "skill_id": "xlsx",
          "type": "anthropic",
          "version": "1"
        },
        {
          "skill_id": "skill_011CZkZFNu9hAbo3jZPRgTmx",
          "type": "custom",
          "version": "2"
        }
      ],
      "system": "You are a general-purpose agent that can research, write code, run commands, and use connected tools to complete the user's task end to end.",
      "tools": [
        {
          "configs": [],
          "default_config": {
            "enabled": true,
            "permission_policy": {
              "type": "always_ask"
            }
          },
          "type": "agent_toolset_20260401"
        }
      ],
      "type": "agent",
      "updated_at": "2026-03-15T10:00:00Z",
      "version": 1
    }
  ],
  "next_page": "next_page"
}
```

## Example (Claude Platform on AWS)

```bash
curl https://aws-external-anthropic.$AWS_REGION.api.aws/v1/agents/$AGENT_ID/versions \
    -H 'anthropic-version: 2026-10-21' \
    -H 'anthropic-beta: managed-agents-2026-04-01' \
    --aws-sigv4 "aws:amz:$AWS_REGION:aws-external-anthropic" \
    --user "$AWS_ACCESS_KEY_ID:$AWS_SECRET_ACCESS_KEY" \
    -H "x-amz-security-token: $AWS_SESSION_TOKEN" \
    -H "anthropic-workspace-id: $ANTHROPIC_AWS_WORKSPACE_ID"
```

## Example (Google Cloud, Anthropic managed)

```bash
curl https://claude.googleapis.com/v1/projects/$ANTHROPIC_GOOGLE_CLOUD_PROJECT/locations/global/workspaces/$ANTHROPIC_GOOGLE_CLOUD_WORKSPACE_ID/invoke/v1/agents/$AGENT_ID/versions \
    -H 'anthropic-version: 2026-10-21' \
    -H 'anthropic-beta: managed-agents-2026-04-01' \
    -H "Authorization: Bearer $(gcloud auth application-default print-access-token)"
```