---
title: List Agents (Amazon Bedrock)
url: https://platform.claude.com/docs/en/api/beta/bedrock/agents/list
---

# List Agents (Amazon Bedrock)

**GET** `/anthropic/v1/agents`

List Agents

## Query parameters

- `"created_at[gte]": optional string`

  Return agents created at or after this time (inclusive).

  format: date-time

- `"created_at[lte]": optional string`

  Return agents created at or before this time (inclusive).

  format: date-time

- `include_archived: optional boolean`

  Include archived agents in results. Defaults to false.

- `limit: optional number`

  Maximum results per page. Default 20, maximum 100.

  format: int32, maximum: 100

- `page: optional string`

  Opaque pagination cursor from a previous response.

## Headers

- `"anthropic-version": optional string`

  The version of the Claude API you want to use.

  Read more about versioning and our version history [here](https://platform.claude.com/docs/en/api/versioning?sdk=http).

- `"anthropic-beta": optional array of AnthropicBeta`

  This endpoint is in beta: requests must send `managed-agents-2026-04-01` in this header.

  - `string`

  - `"computer-use-2024-10-22"`

  - `"computer-use-2025-01-24"`

  - `"output-128k-2025-02-19"`

  - `"mcp-client-2025-04-04"`

  - `"mcp-client-2025-11-20"`

  - `"dev-full-thinking-2025-05-14"`

  - `"interleaved-thinking-2025-05-14"`

  - `"code-execution-2025-05-22"`

  - `"context-1m-2025-08-07"`

  - `"context-management-2025-06-27"`

  - `"model-context-window-exceeded-2025-08-26"`

  - `"fast-mode-2026-02-01"`

  - `"output-300k-2026-03-24"`

  - `"user-profiles-2026-03-24"`

  - `"user-profiles-2026-08-18"`

  - `"user-profiles-2026-09-04"`

  - `"advisor-tool-2026-03-01"`

  - `"managed-agents-2026-04-01"`

  - `"dreaming-2026-04-21"`

  - `"thinking-token-count-2026-05-13"`

  - `"server-side-fallback-2026-06-01"`

  - `"server-side-fallback-2026-07-01"`

  - `"fallback-credit-2026-06-01"`

  - `"fallback-credit-2026-07-01"`

  - `"agent-memory-2026-07-22"`

  - `"mid-conversation-tool-changes-2026-07-01"`

  - `"compact-2026-01-12"`

  - `"computer-use-2025-11-24"`

  - `"mcp-tunnels-2026-06-22"`

  - `"structured-outputs-2025-11-13"`

  - `"task-budgets-2026-03-13"`

  - `"thinking-display-updates-2026-08-18"`

  - `"mid-conversation-output-config-2026-07-01"`

  - `"thinking-binding-controls-2026-08-01"`

  - `"mid-conversation-system-clear-at-2026-08-21"`

  - `"compact-2026-09-04"`

  - `"inline-tools-2026-09-15"`

  - `"mcp-client-2026-09-15"`

  - `"ce-plugins-2026-09-01"`

  - `"spend-limit-reads-2026-09-26"`

  - `"telemetry-destinations-2026-08-11"`

  - `"webhooks-2026-10-07"`

  - `"admin-user-sign-out-2026-10-08"`

  - `"message-threads-2026-08-12"`

  - `"analytics-usage-cost-2026-08-24"`

  - `"experimental-claude-tag-2026-10-21"`

  - `"admin-ip-allowlist-2026-10-22"`

  - `"ce-claude-code-managed-settings-2026-10-06"`

  - `"ce-connectors-2026-09-16"`

  - `"ce-project-tags-2026-10-09"`

  - `"efs-2026-10-01"`

  - `"google-managed-data-controls-2026-09-01"`

  - `"mcp-client-2026-11-21"`

  - `"platform-efs-attestation-2026-11-05"`

  - `"resumption-2026-10-08"`

  - `"thinking-display-titles-2026-12-01"`

  - `"user-profiles-billing-2026-10-01"`

## Returns

- `data: array of BetaManagedAgentsBedrockAgentListItem`

  List of agents.

  - `type: "agent"`

  - `id: string`

    Unique identifier of the agent.

    pattern: ^agent_(local_)?01[1-9A-HJ-NP-Za-km-z]{22}$

  - `archived_at: string or null`

    When the agent was archived. Null if not archived.

    format: date-time

  - `created_at: string`

    When version 1 was created. The same on every version.

    format: date-time

  - `model: BetaManagedAgentsBedrockAgentListItemModel`

    Model the agent uses. A list returns only the model's `id`.

    - `id: BetaManagedAgentsModel`

      The model that will power your agent.

      See [models](https://docs.anthropic.com/en/docs/models-overview) for additional details and options.

      - `"claude-opus-5-6"`

        Powerful intelligence for coding, knowledge work, and long-running agents

      - `"claude-sonnet-5-6"`

        Efficient model for coding and agents

      - `"claude-fable-5-2"`

        Built for the most ambitious work in coding, enterprise workflows, and the sciences

      - `"claude-haiku-5-5"`

        Fastest model for high-volume, real-time tasks

      - `"claude-sonnet-5-5"`

        Efficient model for coding and agents

      - `"claude-opus-5-5"`

        Powerful intelligence for coding, knowledge work, and long-running agents

      - `"claude-fable-5-1"`

        Frontier intelligence for ambitious tasks across coding, scientific discovery, and enterprise workflows

      - `"claude-sonnet-5"`

        Efficient model for coding and agents

      - `"claude-fable-5"`

        Next generation of intelligence for the hardest knowledge work and coding problems

      - `"claude-opus-5"`

        Powerful intelligence for long-running agents and coding

      - `"claude-opus-4-8"`

        Powerful intelligence for long-running agents and coding

      - `"claude-opus-4-7"`

        Powerful intelligence for long-running agents and coding

      - `"claude-opus-4-6"`

        Powerful intelligence for long-running agents and coding

      - `"claude-sonnet-4-6"`

        Best combination of speed and intelligence

      - `"claude-haiku-4-5"`

      - `"claude-haiku-4-5-20251001"`

      - `"claude-opus-4-5"`

        **Deprecated**: Will reach end-of-life on January 22, 2027. Please migrate to claude-opus-5-5. Visit https://docs.anthropic.com/en/docs/resources/model-deprecations for more information.

        Powerful intelligence for long-running agents and coding

      - `"claude-opus-4-5-20251101"`

        **Deprecated**: Will reach end-of-life on January 22, 2027. Please migrate to claude-opus-5-5. Visit https://docs.anthropic.com/en/docs/resources/model-deprecations for more information.

        Powerful intelligence for long-running agents and coding

      - `string`

  - `name: string`

    Human-readable name of the agent.

  - `resource_arn: string or null`

    ARN of the agent itself, not of an IAM role. It never changes. Null for an agent that was created without one.

    maxLength: 512

  - `updated_at: string`

    When this version was written.

    format: date-time

  - `version: number`

    The version of the agent that this item shows. In the list of agents, it is the agent's current version. In the list of an agent's versions, each item shows a different version. Starts at 1 and increments when an update changes the agent.

    format: int32

- `next_page: optional string or null`

  Opaque cursor for the next page. Null or omitted when there are no more results.

  pattern: ^page_[A-Za-z0-9_-]+$

## Example

```bash
curl https://bedrock.$AWS_REGION.amazonaws.com/anthropic/v1/agents \
    -H 'anthropic-version: 2026-10-21' \
    -H 'anthropic-beta: managed-agents-2026-04-01' \
    --aws-sigv4 "aws:amz:$AWS_REGION:bedrock" \
    --user "$AWS_ACCESS_KEY_ID:$AWS_SECRET_ACCESS_KEY" \
    -H "x-amz-security-token: $AWS_SESSION_TOKEN"
```

### Response (200)

```json
{
  "data": [
    {
      "id": "agent_011CZkYpogX7uDKUyvBTophP",
      "archived_at": null,
      "created_at": "2026-03-15T10:00:00Z",
      "model": {
        "id": "us.anthropic.claude-sonnet-5-5"
      },
      "name": "My First Agent",
      "resource_arn": null,
      "type": "agent",
      "updated_at": "2026-03-15T10:00:00Z",
      "version": 1
    }
  ],
  "next_page": "page_N"
}
```