---
title: List Agents
url: https://platform.claude.com/docs/en/api/beta/agents/list
---

# List Agents

See the [Amazon Bedrock version](/docs/en/api/http/beta/bedrock/agents/list.md) of this page.

**GET** `/v1/agents`

List Agents

## Query parameters

- `"created_at[gte]": optional string`

  Return agents created at or after this time (inclusive).

  format: date-time

- `"created_at[lte]": optional string`

  Return agents created at or before this time (inclusive).

  format: date-time

- `include_archived: optional boolean`

  Include archived agents in results. Defaults to false.

- `limit: optional number`

  Maximum results per page. Default 20, maximum 100.

  format: int32, maximum: 100

- `page: optional string`

  Opaque pagination cursor from a previous response.

## Headers

- `"anthropic-version": optional string`

  The version of the Claude API you want to use.

  Read more about versioning and our version history [here](https://platform.claude.com/docs/en/api/versioning?sdk=http).

- `"anthropic-beta": optional array of AnthropicBeta`

  This endpoint is in beta: requests must send `managed-agents-2026-04-01` in this header.

  - `string`

  - `"computer-use-2024-10-22"`

  - `"computer-use-2025-01-24"`

  - `"output-128k-2025-02-19"`

  - `"mcp-client-2025-04-04"`

  - `"mcp-client-2025-11-20"`

  - `"dev-full-thinking-2025-05-14"`

  - `"interleaved-thinking-2025-05-14"`

  - `"code-execution-2025-05-22"`

  - `"context-1m-2025-08-07"`

  - `"context-management-2025-06-27"`

  - `"model-context-window-exceeded-2025-08-26"`

  - `"fast-mode-2026-02-01"`

  - `"output-300k-2026-03-24"`

  - `"user-profiles-2026-03-24"`

  - `"user-profiles-2026-08-18"`

  - `"user-profiles-2026-09-04"`

  - `"advisor-tool-2026-03-01"`

  - `"managed-agents-2026-04-01"`

  - `"dreaming-2026-04-21"`

  - `"thinking-token-count-2026-05-13"`

  - `"server-side-fallback-2026-06-01"`

  - `"server-side-fallback-2026-07-01"`

  - `"fallback-credit-2026-06-01"`

  - `"fallback-credit-2026-07-01"`

  - `"agent-memory-2026-07-22"`

  - `"mid-conversation-tool-changes-2026-07-01"`

  - `"compact-2026-01-12"`

  - `"computer-use-2025-11-24"`

  - `"mcp-tunnels-2026-06-22"`

  - `"structured-outputs-2025-11-13"`

  - `"task-budgets-2026-03-13"`

  - `"thinking-display-updates-2026-08-18"`

  - `"mid-conversation-output-config-2026-07-01"`

  - `"thinking-binding-controls-2026-08-01"`

  - `"mid-conversation-system-clear-at-2026-08-21"`

  - `"compact-2026-09-04"`

  - `"inline-tools-2026-09-15"`

  - `"mcp-client-2026-09-15"`

  - `"ce-plugins-2026-09-01"`

  - `"spend-limit-reads-2026-09-26"`

  - `"telemetry-destinations-2026-08-11"`

  - `"webhooks-2026-10-07"`

  - `"admin-user-sign-out-2026-10-08"`

  - `"message-threads-2026-08-12"`

  - `"analytics-usage-cost-2026-08-24"`

  - `"experimental-claude-tag-2026-10-21"`

  - `"admin-ip-allowlist-2026-10-22"`

  - `"ce-claude-code-managed-settings-2026-10-06"`

  - `"ce-connectors-2026-09-16"`

  - `"ce-project-tags-2026-10-09"`

  - `"efs-2026-10-01"`

  - `"google-managed-data-controls-2026-09-01"`

  - `"mcp-client-2026-11-21"`

  - `"platform-efs-attestation-2026-11-05"`

  - `"resumption-2026-10-08"`

  - `"thinking-display-titles-2026-12-01"`

  - `"user-profiles-billing-2026-10-01"`

- `"anthropic-workspace-id": optional string`

  Optional header to select the Workspace for this request. The value is a Workspace ID (for example, `wrkspc_011CZkZaBF1tNoB5wlCeusgy`).

  Only needed for credentials that can act on more than one Workspace. A credential that belongs to a specific Workspace may omit it; if sent, it must match that Workspace.

## Returns

- `data: array of BetaManagedAgentsAgent`

  List of agents.

  - `type: "agent"`

  - `id: string`

  - `archived_at: string or null`

    When the agent was archived. Null if not archived.

    format: date-time

  - `created_at: string`

    A timestamp in RFC 3339 format

    format: date-time

  - `description: string or null`

  - `execution_identity: BetaManagedAgentsExecutionIdentity`

    Execution principal for runs of this agent. Always present; `{"type": "service_account"}` when runs carry no customer-named principal.

    - `BetaManagedAgentsAWSRoleExecutionIdentity object`

      An AWS IAM role principal as returned in API responses.

      - `type: "aws_role"`

      - `role_arn: string`

        The IAM role's ARN.

    - `BetaManagedAgentsServiceAccountExecutionIdentity object`

      The Anthropic-managed service account as returned in API responses.

      - `type: "service_account"`

  - `mcp_servers: array of BetaManagedAgentsMCPServerURLDefinition`

    - `type: "url"`

    - `name: string`

    - `url: string`

  - `metadata: map[string]`

  - `model: BetaManagedAgentsModelConfig`

    Model identifier and configuration.

    - `id: BetaManagedAgentsModel`

      The model that will power your agent.

      See [models](https://docs.anthropic.com/en/docs/models-overview) for additional details and options.

      - `"claude-opus-5-6"`

        Powerful intelligence for coding, knowledge work, and long-running agents

      - `"claude-sonnet-5-6"`

        Efficient model for coding and agents

      - `"claude-fable-5-2"`

        Built for the most ambitious work in coding, enterprise workflows, and the sciences

      - `"claude-haiku-5-5"`

        Fastest model for high-volume, real-time tasks

      - `"claude-sonnet-5-5"`

        Efficient model for coding and agents

      - `"claude-opus-5-5"`

        Powerful intelligence for coding, knowledge work, and long-running agents

      - `"claude-fable-5-1"`

        Frontier intelligence for ambitious tasks across coding, scientific discovery, and enterprise workflows

      - `"claude-sonnet-5"`

        Efficient model for coding and agents

      - `"claude-fable-5"`

        Next generation of intelligence for the hardest knowledge work and coding problems

      - `"claude-opus-5"`

        Powerful intelligence for long-running agents and coding

      - `"claude-opus-4-8"`

        Powerful intelligence for long-running agents and coding

      - `"claude-opus-4-7"`

        Powerful intelligence for long-running agents and coding

      - `"claude-opus-4-6"`

        Powerful intelligence for long-running agents and coding

      - `"claude-sonnet-4-6"`

        Best combination of speed and intelligence

      - `"claude-haiku-4-5"`

      - `"claude-haiku-4-5-20251001"`

      - `"claude-opus-4-5"`

        **Deprecated**: Will reach end-of-life on January 22, 2027. Please migrate to claude-opus-5-5. Visit https://docs.anthropic.com/en/docs/resources/model-deprecations for more information.

        Powerful intelligence for long-running agents and coding

      - `"claude-opus-4-5-20251101"`

        **Deprecated**: Will reach end-of-life on January 22, 2027. Please migrate to claude-opus-5-5. Visit https://docs.anthropic.com/en/docs/resources/model-deprecations for more information.

        Powerful intelligence for long-running agents and coding

      - `string`

    - `effort: optional BetaManagedAgentsEffortLow or BetaManagedAgentsEffortMedium or BetaManagedAgentsEffortHigh or 2 more`

      How hard Claude works on each inference call. One of `low`, `medium`, `high`, `xhigh`, `max`. Always present; resolved to the per-model default at save time when not supplied.

      - `BetaManagedAgentsEffortLow object`

        Low effort. Favors latency over reasoning depth.

        - `type: "low"`

      - `BetaManagedAgentsEffortMedium object`

        Medium effort. Balances latency and reasoning depth.

        - `type: "medium"`

      - `BetaManagedAgentsEffortHigh object`

        High effort. Favors reasoning depth.

        - `type: "high"`

      - `BetaManagedAgentsEffortXHigh object`

        Extra-high effort. Not all models accept this level.

        - `type: "xhigh"`

      - `BetaManagedAgentsEffortMax object`

        Maximum effort. Favors reasoning depth over latency.

        - `type: "max"`

    - `inference_geo: optional string`

      Geographic region for model inference. When unset, requests fall through to the workspace's default_inference_geo.

    - `speed: optional "standard" or "fast"`

      Inference speed mode. `fast` provides significantly faster output token generation at premium pricing. Defaults to `standard`. Not all models support `fast`; invalid combinations are rejected at create time.

      - `"standard"`

      - `"fast"`

  - `multiagent: BetaManagedAgentsMultiagent or null`

    Multiagent orchestration configuration. Null when the agent is single-threaded.

    - `BetaManagedAgentsMultiagentCoordinator object`

      Resolved coordinator topology with a concrete agent roster.

      - `type: "coordinator"`

      - `agents: array of BetaManagedAgentsAgentReference or BetaManagedAgentsAdvisor`

        Agents the coordinator may spawn as session threads, each resolved to a specific version.

        - `BetaManagedAgentsAgentReference object`

          A resolved agent reference with a concrete version.

          - `type: "agent"`

          - `id: string`

          - `version: number`

            format: int32

        - `BetaManagedAgentsAdvisor object`

          Platform advisor roster entry: a model the session's primary thread may consult mid-turn.

          - `type: "advisor"`

          - `model: string`

            The advisor model id.

    - `BetaManagedAgentsMultiagent20261001 object`

      Resolved multiagent configuration with three members, each enabled or disabled on its own.

      - `type: "multiagent_20261001"`

      - `advisor: BetaManagedAgentsMultiagentAdvisor`

        Whether the session's primary thread can consult an advisor model.

        - `BetaManagedAgentsMultiagentAdvisorEnabled object`

          The session's primary thread can consult `model` mid-turn.

          - `type: "enabled"`

          - `model: string`

            The advisor model id.

        - `BetaManagedAgentsMultiagentAdvisorDisabled object`

          The agent has no advisor.

          - `type: "disabled"`

      - `subagents: BetaManagedAgentsMultiagentSubagents`

        Whether the agent can spawn session threads.

        - `BetaManagedAgentsMultiagentSubagentsEnabled object`

          The agent can spawn session threads.

          - `type: "enabled"`

          - `inline_agents: BetaManagedAgentsMultiagentInlineAgents`

            Whether the agent can define inline agents, which are not saved, when it spawns session threads.

            - `BetaManagedAgentsMultiagentInlineAgentsEnabled object`

              The agent can define inline agents.

              - `type: "enabled"`

            - `BetaManagedAgentsMultiagentInlineAgentsDisabled object`

              The agent cannot define inline agents.

              - `type: "disabled"`

          - `predefined_agents: array of BetaManagedAgentsAgentReference`

            Predefined agents, which are saved agents that this agent can spawn as session threads, each resolved to a specific version.

            - `type: "agent"`

            - `id: string`

            - `version: number`

              format: int32

        - `BetaManagedAgentsMultiagentSubagentsDisabled object`

          The agent cannot spawn session threads.

          - `type: "disabled"`

      - `workflows: BetaManagedAgentsMultiagentWorkflows`

        Whether the agent can start workflow runs.

        - `BetaManagedAgentsMultiagentWorkflowsEnabled object`

          The agent can start workflow runs.

          - `type: "enabled"`

          - `inline_agents: BetaManagedAgentsMultiagentInlineAgents`

            Whether a run's plan can define inline agents, which are not saved.

          - `predefined_agents: array of BetaManagedAgentsAgentReference`

            Predefined agents, which are saved agents that a run's plan can use, each resolved to a specific version.

            - `type: "agent"`

            - `id: string`

            - `version: number`

              format: int32

        - `BetaManagedAgentsMultiagentWorkflowsDisabled object`

          The agent cannot start workflow runs.

          - `type: "disabled"`

  - `name: string`

  - `skills: array of BetaManagedAgentsAnthropicSkill or BetaManagedAgentsCustomSkill`

    - `BetaManagedAgentsAnthropicSkill object`

      A resolved Anthropic-managed skill.

      - `type: "anthropic"`

      - `skill_id: string`

      - `version: string`

    - `BetaManagedAgentsCustomSkill object`

      A resolved user-created custom skill.

      - `type: "custom"`

      - `skill_id: string`

      - `version: string`

  - `system: string or null`

  - `tools: array of BetaManagedAgentsAgentToolset20260401 or BetaManagedAgentsMCPToolset or BetaManagedAgentsCustomTool`

    - `BetaManagedAgentsAgentToolset20260401 object`

      - `type: "agent_toolset_20260401"`

      - `configs: array of BetaManagedAgentsAgentToolConfig`

        - `BetaManagedAgentsBashToolConfig object`

          Configuration for the bash tool.

          - `type: "bash"`

          - `enabled: boolean`

          - `name: "bash"`

          - `permission_policy: BetaManagedAgentsAlwaysAllowPolicy or BetaManagedAgentsAlwaysAskPolicy or BetaManagedAgentsAutoPolicy`

            Permission policy for tool execution.

            - `BetaManagedAgentsAlwaysAllowPolicy object`

              Tool calls are automatically approved without user confirmation.

              - `type: "always_allow"`

            - `BetaManagedAgentsAlwaysAskPolicy object`

              Tool calls require user confirmation before execution.

              - `type: "always_ask"`

            - `BetaManagedAgentsAutoPolicy object`

              The server decides each tool call individually: it judges, from the tool, its input, and the session content so far, whether the call is safe to execute or high-risk, and evaluates it to allow when judged safe and to deny when judged high-risk. A call the server cannot reach a judgement on evaluates to ask, or for some causes to deny, for example when the organization is out of credits or has reached a spend limit.

              - `type: "auto"`

        - `BetaManagedAgentsEditToolConfig object`

          Configuration for the edit tool.

          - `type: "edit"`

          - `enabled: boolean`

          - `name: "edit"`

          - `permission_policy: BetaManagedAgentsAlwaysAllowPolicy or BetaManagedAgentsAlwaysAskPolicy or BetaManagedAgentsAutoPolicy`

            Permission policy for tool execution.

            - `BetaManagedAgentsAlwaysAllowPolicy object`

              Tool calls are automatically approved without user confirmation.

            - `BetaManagedAgentsAlwaysAskPolicy object`

              Tool calls require user confirmation before execution.

            - `BetaManagedAgentsAutoPolicy object`

              The server decides each tool call individually: it judges, from the tool, its input, and the session content so far, whether the call is safe to execute or high-risk, and evaluates it to allow when judged safe and to deny when judged high-risk. A call the server cannot reach a judgement on evaluates to ask, or for some causes to deny, for example when the organization is out of credits or has reached a spend limit.

        - `BetaManagedAgentsReadToolConfig object`

          Configuration for the read tool.

          - `type: "read"`

          - `enabled: boolean`

          - `name: "read"`

          - `permission_policy: BetaManagedAgentsAlwaysAllowPolicy or BetaManagedAgentsAlwaysAskPolicy or BetaManagedAgentsAutoPolicy`

            Permission policy for tool execution.

            - `BetaManagedAgentsAlwaysAllowPolicy object`

              Tool calls are automatically approved without user confirmation.

            - `BetaManagedAgentsAlwaysAskPolicy object`

              Tool calls require user confirmation before execution.

            - `BetaManagedAgentsAutoPolicy object`

              The server decides each tool call individually: it judges, from the tool, its input, and the session content so far, whether the call is safe to execute or high-risk, and evaluates it to allow when judged safe and to deny when judged high-risk. A call the server cannot reach a judgement on evaluates to ask, or for some causes to deny, for example when the organization is out of credits or has reached a spend limit.

        - `BetaManagedAgentsWriteToolConfig object`

          Configuration for the write tool.

          - `type: "write"`

          - `enabled: boolean`

          - `name: "write"`

          - `permission_policy: BetaManagedAgentsAlwaysAllowPolicy or BetaManagedAgentsAlwaysAskPolicy or BetaManagedAgentsAutoPolicy`

            Permission policy for tool execution.

            - `BetaManagedAgentsAlwaysAllowPolicy object`

              Tool calls are automatically approved without user confirmation.

            - `BetaManagedAgentsAlwaysAskPolicy object`

              Tool calls require user confirmation before execution.

            - `BetaManagedAgentsAutoPolicy object`

              The server decides each tool call individually: it judges, from the tool, its input, and the session content so far, whether the call is safe to execute or high-risk, and evaluates it to allow when judged safe and to deny when judged high-risk. A call the server cannot reach a judgement on evaluates to ask, or for some causes to deny, for example when the organization is out of credits or has reached a spend limit.

        - `BetaManagedAgentsGlobToolConfig object`

          Configuration for the glob tool.

          - `type: "glob"`

          - `enabled: boolean`

          - `name: "glob"`

          - `permission_policy: BetaManagedAgentsAlwaysAllowPolicy or BetaManagedAgentsAlwaysAskPolicy or BetaManagedAgentsAutoPolicy`

            Permission policy for tool execution.

            - `BetaManagedAgentsAlwaysAllowPolicy object`

              Tool calls are automatically approved without user confirmation.

            - `BetaManagedAgentsAlwaysAskPolicy object`

              Tool calls require user confirmation before execution.

            - `BetaManagedAgentsAutoPolicy object`

              The server decides each tool call individually: it judges, from the tool, its input, and the session content so far, whether the call is safe to execute or high-risk, and evaluates it to allow when judged safe and to deny when judged high-risk. A call the server cannot reach a judgement on evaluates to ask, or for some causes to deny, for example when the organization is out of credits or has reached a spend limit.

        - `BetaManagedAgentsGrepToolConfig object`

          Configuration for the grep tool.

          - `type: "grep"`

          - `enabled: boolean`

          - `name: "grep"`

          - `permission_policy: BetaManagedAgentsAlwaysAllowPolicy or BetaManagedAgentsAlwaysAskPolicy or BetaManagedAgentsAutoPolicy`

            Permission policy for tool execution.

            - `BetaManagedAgentsAlwaysAllowPolicy object`

              Tool calls are automatically approved without user confirmation.

            - `BetaManagedAgentsAlwaysAskPolicy object`

              Tool calls require user confirmation before execution.

            - `BetaManagedAgentsAutoPolicy object`

              The server decides each tool call individually: it judges, from the tool, its input, and the session content so far, whether the call is safe to execute or high-risk, and evaluates it to allow when judged safe and to deny when judged high-risk. A call the server cannot reach a judgement on evaluates to ask, or for some causes to deny, for example when the organization is out of credits or has reached a spend limit.

        - `BetaManagedAgentsWebFetchToolConfig object`

          Configuration for the web_fetch tool.

          - `type: "web_fetch"`

          - `enabled: boolean`

          - `name: "web_fetch"`

          - `permission_policy: BetaManagedAgentsAlwaysAllowPolicy or BetaManagedAgentsAlwaysAskPolicy or BetaManagedAgentsAutoPolicy`

            Permission policy for tool execution.

            - `BetaManagedAgentsAlwaysAllowPolicy object`

              Tool calls are automatically approved without user confirmation.

            - `BetaManagedAgentsAlwaysAskPolicy object`

              Tool calls require user confirmation before execution.

            - `BetaManagedAgentsAutoPolicy object`

              The server decides each tool call individually: it judges, from the tool, its input, and the session content so far, whether the call is safe to execute or high-risk, and evaluates it to allow when judged safe and to deny when judged high-risk. A call the server cannot reach a judgement on evaluates to ask, or for some causes to deny, for example when the organization is out of credits or has reached a spend limit.

          - `url_sources: BetaManagedAgentsWebFetchURLSources or null`

            Which sources contribute URLs the tool may fetch, always in the object form. Null when not set, which allows every source.

            - `client_tool_results: BetaManagedAgentsWebFetchURLSourceToolFilter or null`

              Which custom tools' results contribute URLs that may be fetched. Null when not set, which allows every custom tool's results.

              - `BetaManagedAgentsWebFetchURLSourceAll object`

                Every URL from this source may be fetched. This is the default.

                - `type: "all"`

              - `BetaManagedAgentsWebFetchURLSourceNone object`

                This source contributes no URLs that may be fetched.

                - `type: "none"`

              - `BetaManagedAgentsWebFetchURLSourceOnly object`

                Only the named tools' results contribute URLs that may be fetched.

                - `type: "only"`

                - `tools: array of BetaManagedAgentsWebFetchURLSourceToolReference`

                  The tools whose results contribute. Between 1 and 128 entries, each with a different name. An empty list is rejected; use "none" to allow no tool's results.

                  - `type: "tool_reference"`

                    Must be "tool_reference".

                  - `name: string`

                    Name of the tool. Compared exactly, so upper and lower case letters are different.

                    minLength: 1, maxLength: 128

              - `BetaManagedAgentsWebFetchURLSourceExcept object`

                Every tool's results contribute URLs that may be fetched, except the named tools' results.

                - `type: "except"`

                - `tools: array of BetaManagedAgentsWebFetchURLSourceToolReference`

                  The tools whose results do not contribute. Between 1 and 128 entries, each with a different name. An empty list is rejected; use "all" to leave out no tool's results.

                  - `type: "tool_reference"`

                    Must be "tool_reference".

                  - `name: string`

                    Name of the tool. Compared exactly, so upper and lower case letters are different.

                    minLength: 1, maxLength: 128

            - `server_tool_results: BetaManagedAgentsWebFetchURLSourceToolFilter or null`

              Which of the web_search and web_fetch tools' results contribute URLs that may be fetched. Null when not set, which allows both.

            - `user_input: BetaManagedAgentsWebFetchURLSourceUserInput or null`

              Whether URLs in the text of user messages may be fetched. Null when not set, which allows them.

              - `BetaManagedAgentsWebFetchURLSourceAll object`

                Every URL from this source may be fetched. This is the default.

              - `BetaManagedAgentsWebFetchURLSourceNone object`

                This source contributes no URLs that may be fetched.

          - `allowed_domains: optional array of string`

          - `blocked_domains: optional array of string`

          - `max_content_tokens: optional number or null`

            format: int32

        - `BetaManagedAgentsWebSearchToolConfig object`

          Configuration for the web_search tool.

          - `type: "web_search"`

          - `enabled: boolean`

          - `name: "web_search"`

          - `permission_policy: BetaManagedAgentsAlwaysAllowPolicy or BetaManagedAgentsAlwaysAskPolicy or BetaManagedAgentsAutoPolicy`

            Permission policy for tool execution.

            - `BetaManagedAgentsAlwaysAllowPolicy object`

              Tool calls are automatically approved without user confirmation.

            - `BetaManagedAgentsAlwaysAskPolicy object`

              Tool calls require user confirmation before execution.

            - `BetaManagedAgentsAutoPolicy object`

              The server decides each tool call individually: it judges, from the tool, its input, and the session content so far, whether the call is safe to execute or high-risk, and evaluates it to allow when judged safe and to deny when judged high-risk. A call the server cannot reach a judgement on evaluates to ask, or for some causes to deny, for example when the organization is out of credits or has reached a spend limit.

          - `allowed_domains: optional array of string`

          - `blocked_domains: optional array of string`

          - `user_location: optional BetaManagedAgentsUserLocation or null`

            Approximate user location for search result localization.

            - `type: "approximate"`

              Location precision. Only "approximate" is supported.

            - `city: optional string or null`

              City name.

              minLength: 1, maxLength: 255

            - `country: optional string or null`

              Two-letter ISO 3166-1 country code, uppercase.

              pattern: ^[A-Z]{2}$

            - `region: optional string or null`

              Region or state name.

              minLength: 1, maxLength: 255

            - `timezone: optional string or null`

              IANA timezone identifier, e.g. "America/Los_Angeles".

              minLength: 1, maxLength: 255

      - `default_config: BetaManagedAgentsAgentToolsetDefaultConfig`

        Resolved default configuration for agent tools.

        - `enabled: boolean`

        - `permission_policy: BetaManagedAgentsAlwaysAllowPolicy or BetaManagedAgentsAlwaysAskPolicy or BetaManagedAgentsAutoPolicy`

          Permission policy for tool execution.

          - `BetaManagedAgentsAlwaysAllowPolicy object`

            Tool calls are automatically approved without user confirmation.

          - `BetaManagedAgentsAlwaysAskPolicy object`

            Tool calls require user confirmation before execution.

          - `BetaManagedAgentsAutoPolicy object`

            The server decides each tool call individually: it judges, from the tool, its input, and the session content so far, whether the call is safe to execute or high-risk, and evaluates it to allow when judged safe and to deny when judged high-risk. A call the server cannot reach a judgement on evaluates to ask, or for some causes to deny, for example when the organization is out of credits or has reached a spend limit.

    - `BetaManagedAgentsMCPToolset object`

      - `type: "mcp_toolset"`

      - `configs: array of BetaManagedAgentsMCPToolConfig`

        - `enabled: boolean`

        - `name: string`

        - `permission_policy: BetaManagedAgentsAlwaysAllowPolicy or BetaManagedAgentsAlwaysAskPolicy or BetaManagedAgentsAutoPolicy`

          Permission policy for tool execution.

          - `BetaManagedAgentsAlwaysAllowPolicy object`

            Tool calls are automatically approved without user confirmation.

          - `BetaManagedAgentsAlwaysAskPolicy object`

            Tool calls require user confirmation before execution.

          - `BetaManagedAgentsAutoPolicy object`

            The server decides each tool call individually: it judges, from the tool, its input, and the session content so far, whether the call is safe to execute or high-risk, and evaluates it to allow when judged safe and to deny when judged high-risk. A call the server cannot reach a judgement on evaluates to ask, or for some causes to deny, for example when the organization is out of credits or has reached a spend limit.

      - `default_config: BetaManagedAgentsMCPToolsetDefaultConfig`

        Resolved default configuration for all tools from an MCP server.

        - `enabled: boolean`

        - `permission_policy: BetaManagedAgentsAlwaysAllowPolicy or BetaManagedAgentsAlwaysAskPolicy or BetaManagedAgentsAutoPolicy`

          Permission policy for tool execution.

          - `BetaManagedAgentsAlwaysAllowPolicy object`

            Tool calls are automatically approved without user confirmation.

          - `BetaManagedAgentsAlwaysAskPolicy object`

            Tool calls require user confirmation before execution.

          - `BetaManagedAgentsAutoPolicy object`

            The server decides each tool call individually: it judges, from the tool, its input, and the session content so far, whether the call is safe to execute or high-risk, and evaluates it to allow when judged safe and to deny when judged high-risk. A call the server cannot reach a judgement on evaluates to ask, or for some causes to deny, for example when the organization is out of credits or has reached a spend limit.

      - `mcp_server_name: string`

    - `BetaManagedAgentsCustomTool object`

      A custom tool as returned in API responses.

      - `type: "custom"`

      - `description: string`

      - `input_schema: BetaManagedAgentsCustomToolInputSchema`

        JSON Schema for custom tool input parameters.

        - `type: "object"`

        - `properties: optional map[unknown] or null`

        - `required: optional array of string or null`

      - `name: string`

      - `permission_policy: optional BetaManagedAgentsAlwaysAllowPolicy or BetaManagedAgentsAlwaysAskPolicy or BetaManagedAgentsAutoPolicy`

        Permission policy for this tool. Can be absent when none was set, which means always_allow.

        - `BetaManagedAgentsAlwaysAllowPolicy object`

          Tool calls are automatically approved without user confirmation.

        - `BetaManagedAgentsAlwaysAskPolicy object`

          Tool calls require user confirmation before execution.

        - `BetaManagedAgentsAutoPolicy object`

          The server decides each tool call individually: it judges, from the tool, its input, and the session content so far, whether the call is safe to execute or high-risk, and evaluates it to allow when judged safe and to deny when judged high-risk. A call the server cannot reach a judgement on evaluates to ask, or for some causes to deny, for example when the organization is out of credits or has reached a spend limit.

  - `updated_at: string`

    A timestamp in RFC 3339 format

    format: date-time

  - `version: number`

    The agent's current version. Starts at 1 and increments when the agent is modified.

    format: int32

- `next_page: optional string or null`

  Opaque cursor for the next page. Null when no more results.

## Example

```bash
curl https://api.anthropic.com/v1/agents \
    -H 'anthropic-version: 2026-10-21' \
    -H 'anthropic-beta: managed-agents-2026-04-01' \
    -H "Authorization: Bearer $ANTHROPIC_API_KEY"
```

### Response (200)

```json
{
  "data": [
    {
      "id": "agent_011CZkYpogX7uDKUyvBTophP",
      "archived_at": null,
      "created_at": "2026-03-15T10:00:00Z",
      "description": "A general-purpose starter agent.",
      "execution_identity": {
        "type": "service_account"
      },
      "mcp_servers": [
        {
          "name": "example-mcp",
          "type": "url",
          "url": "https://example-server.modelcontextprotocol.io/sse"
        }
      ],
      "metadata": {
        "foo": "bar"
      },
      "model": {
        "id": "claude-opus-5-5",
        "effort": {
          "type": "low"
        },
        "inference_geo": "inference_geo",
        "speed": "standard"
      },
      "multiagent": null,
      "name": "My First Agent",
      "skills": [
        {
          "skill_id": "xlsx",
          "type": "anthropic",
          "version": "1"
        },
        {
          "skill_id": "skill_011CZkZFNu9hAbo3jZPRgTmx",
          "type": "custom",
          "version": "2"
        }
      ],
      "system": "You are a general-purpose agent that can research, write code, run commands, and use connected tools to complete the user's task end to end.",
      "tools": [
        {
          "configs": [],
          "default_config": {
            "enabled": true,
            "permission_policy": {
              "type": "always_ask"
            }
          },
          "type": "agent_toolset_20260401"
        }
      ],
      "type": "agent",
      "updated_at": "2026-03-15T10:00:00Z",
      "version": 1
    }
  ],
  "next_page": "next_page"
}
```

## Example (Claude Platform on AWS)

```bash
curl https://aws-external-anthropic.$AWS_REGION.api.aws/v1/agents \
    -H 'anthropic-version: 2026-10-21' \
    -H 'anthropic-beta: managed-agents-2026-04-01' \
    --aws-sigv4 "aws:amz:$AWS_REGION:aws-external-anthropic" \
    --user "$AWS_ACCESS_KEY_ID:$AWS_SECRET_ACCESS_KEY" \
    -H "x-amz-security-token: $AWS_SESSION_TOKEN" \
    -H "anthropic-workspace-id: $ANTHROPIC_AWS_WORKSPACE_ID"
```

## Example (Google Cloud, Anthropic managed)

```bash
curl https://claude.googleapis.com/v1/projects/$ANTHROPIC_GOOGLE_CLOUD_PROJECT/locations/global/workspaces/$ANTHROPIC_GOOGLE_CLOUD_WORKSPACE_ID/invoke/v1/agents \
    -H 'anthropic-version: 2026-10-21' \
    -H 'anthropic-beta: managed-agents-2026-04-01' \
    -H "Authorization: Bearer $(gcloud auth application-default print-access-token)"
```