---
title: List API Keys
url: https://platform.claude.com/docs/en/api/beta/organization/api_keys/list
---

# List API Keys

**GET** `/v1/organizations/api_keys`

List API Keys

## Query parameters

- `after_id: optional string`

  ID of the object to use as a cursor for pagination. When provided, returns the page of results immediately after this object.

- `before_id: optional string`

  ID of the object to use as a cursor for pagination. When provided, returns the page of results immediately before this object.

- `created_by_user_id: optional string`

  Filter by the ID of the User who created the object.

- `"key_types[]": optional array of BetaAPIKeyType`

  Filter by type of API key. Admin API keys are listed only if you ask for them.

  - `"legacy_admin"`

  - `"legacy_workspace"`

  - `"service_account"`

  - `"user"`

- `limit: optional number`

  Number of items to return per page.

  Defaults to `20`. Ranges from `1` to `1000`.

  default: 20, minimum: 1, maximum: 1000

- `"principal_ids[]": optional array of string`

  Filter by the ID of the user or service account that the API key acts as.
  An empty value matches the API keys that act as neither.

- `status: optional "active" or "archived" or "expired" or "inactive"`

  Filter by API key status.

  - `"active"`

  - `"archived"`

  - `"expired"`

  - `"inactive"`

- `workspace_id: optional string`

  Filter by Workspace ID.

## Headers

- `"anthropic-version": optional string`

  The version of the Claude API you want to use.

  Read more about versioning and our version history [here](https://platform.claude.com/docs/en/api/versioning?sdk=http).

## Returns

- `data: array of BetaAPIKey`

  - `type: "api_key"`

    Object type.

    For API Keys, this is always `"api_key"`.

    default: api_key

  - `id: string`

    ID of the API key.

  - `created_at: string`

    RFC 3339 datetime string indicating when the API Key was created.

    format: date-time

  - `created_by: BetaAPIKeyCreatedBy or null`

    The ID and type of the actor that created the API key, or `null` when the
    creator is not recorded (legacy, workload-identity-federated, or
    system-created keys).

    - `type: "service_account" or "user"`

      Type of the actor that created the object.

      - `"service_account"`

      - `"user"`

    - `id: string`

      ID of the actor that created the object.

  - `expires_at: string or null`

    RFC 3339 datetime string indicating when the API Key expires, or `null` if it never expires.

    format: date-time

  - `key_type: BetaAPIKeyType`

    Type of the API key.

    - `"user"` or `"service_account"`: acts as the user or service account in `principal`.
    - `"legacy_workspace"`: has a Workspace and no `principal`.
    - `"legacy_admin"`: an Admin API key, which has no Workspace and no `principal`.

    No type will ever need more data, because `principal` and `scope` hold it.

    - `"legacy_admin"`

    - `"legacy_workspace"`

    - `"service_account"`

    - `"user"`

  - `name: string`

    Name of the API key.

  - `partial_key_hint: string or null`

    Partially redacted hint for the API key.

  - `principal: BetaAPIKeyUserActor or BetaAPIKeyServiceAccountActor or null`

    The principal the API key acts as (a User or a Service Account), or `null` if the API key is not bound to a principal.

    - `BetaAPIKeyUserActor object`

      - `type: "user_actor"`

        Principal type. Always `"user_actor"` for a User.

        default: user_actor

      - `user_id: string`

        ID of the User the API key acts as.

    - `BetaAPIKeyServiceAccountActor object`

      - `type: "service_account_actor"`

        Principal type. Always `"service_account_actor"` for a Service Account.

        default: service_account_actor

      - `service_account_id: string`

        ID of the Service Account the API key acts as.

  - `scope: BetaAPIKeyOrganizationScope or BetaAPIKeyWorkspaceScope`

    Where the API key belongs: its Workspace (`{"type": "workspace", "workspace_id": "wrkspc_..."}`, with the Workspace's real ID even when it is the organization's default Workspace), or the organization (`{"type": "organization"}`) for an Admin API key or a principal-bound API key that has no Workspace.

    - `BetaAPIKeyOrganizationScope object`

      - `type: "organization"`

        Scope type. Always `"organization"`: the API key has no Workspace. Only a principal-bound API key or an Admin API key can have this scope.

        default: organization

    - `BetaAPIKeyWorkspaceScope object`

      - `type: "workspace"`

        Scope type. Always `"workspace"`: the API key belongs to one Workspace.

        default: workspace

      - `workspace_id: string`

        ID of the Workspace the API key belongs to, including when it is the organization's default Workspace.

  - `status: "active" or "archived" or "expired" or "inactive"`

    Status of the API key.

    - `"active"`

    - `"archived"`

    - `"expired"`

    - `"inactive"`

- `first_id: string or null`

  First ID in the `data` list. Can be used as the `before_id` for the previous page.

- `has_more: boolean`

  Indicates if there are more results in the requested page direction.

- `last_id: string or null`

  Last ID in the `data` list. Can be used as the `after_id` for the next page.

## Example

```bash
curl https://api.anthropic.com/v1/organizations/api_keys \
    -H 'anthropic-version: 2026-10-21' \
    -H "Authorization: Bearer $ANTHROPIC_API_KEY"
```

### Response (200)

```json
{
  "data": [
    {
      "id": "apikey_01BcDeFgHjKmNpQrStUvWxYz",
      "created_at": "2024-10-30T23:58:27.427722Z",
      "created_by": {
        "id": "user_01WxYzAbCdEfGhJkMnPqRsTu",
        "type": "user"
      },
      "expires_at": "2024-10-30T23:58:27.427722Z",
      "key_type": "user",
      "name": "Developer Key",
      "partial_key_hint": "sk-ant-api03-R2D...igAA",
      "principal": {
        "type": "user_actor",
        "user_id": "user_01WxYzAbCdEfGhJkMnPqRsTu"
      },
      "scope": {
        "type": "workspace",
        "workspace_id": "wrkspc_01AbCdEfGhJkLmNpQrStUvWx"
      },
      "status": "active",
      "type": "api_key"
    }
  ],
  "first_id": "first_id",
  "has_more": true,
  "last_id": "last_id"
}
```