---
title: List Bundle Credentials
url: https://platform.claude.com/docs/en/api/beta/organization/claude_tag/bundles/credentials/list
---

# List Bundle Credentials

**GET** `/v1/organizations/claude_tag/bundles/{bundle_id}/credentials`

List the credentials a Bundle holds, newest first by `created_at`. No secret is returned.

## Path parameters

- `bundle_id: string`

  The Bundle's identifier, starting with `capp_`.

## Query parameters

- `limit: optional number`

  Number of items to return per page, between 1 and 100. Defaults to 20.

  format: int32, maximum: 100

- `page: optional string`

  Opaque cursor from a previous response's `next_page`.

## Headers

- `"anthropic-version": optional string`

  The version of the Claude API you want to use.

  Read more about versioning and our version history [here](https://platform.claude.com/docs/en/api/versioning?sdk=http).

- `"anthropic-beta": optional array of AnthropicBeta`

  This endpoint is in beta: requests must send `experimental-claude-tag-2026-10-21` in this header.

  - `string`

  - `"computer-use-2024-10-22"`

  - `"computer-use-2025-01-24"`

  - `"output-128k-2025-02-19"`

  - `"mcp-client-2025-04-04"`

  - `"mcp-client-2025-11-20"`

  - `"dev-full-thinking-2025-05-14"`

  - `"interleaved-thinking-2025-05-14"`

  - `"code-execution-2025-05-22"`

  - `"context-1m-2025-08-07"`

  - `"context-management-2025-06-27"`

  - `"model-context-window-exceeded-2025-08-26"`

  - `"fast-mode-2026-02-01"`

  - `"output-300k-2026-03-24"`

  - `"user-profiles-2026-03-24"`

  - `"user-profiles-2026-08-18"`

  - `"user-profiles-2026-09-04"`

  - `"advisor-tool-2026-03-01"`

  - `"managed-agents-2026-04-01"`

  - `"dreaming-2026-04-21"`

  - `"thinking-token-count-2026-05-13"`

  - `"server-side-fallback-2026-06-01"`

  - `"server-side-fallback-2026-07-01"`

  - `"fallback-credit-2026-06-01"`

  - `"fallback-credit-2026-07-01"`

  - `"agent-memory-2026-07-22"`

  - `"mid-conversation-tool-changes-2026-07-01"`

  - `"compact-2026-01-12"`

  - `"computer-use-2025-11-24"`

  - `"mcp-tunnels-2026-06-22"`

  - `"structured-outputs-2025-11-13"`

  - `"task-budgets-2026-03-13"`

  - `"thinking-display-updates-2026-08-18"`

  - `"mid-conversation-output-config-2026-07-01"`

  - `"thinking-binding-controls-2026-08-01"`

  - `"mid-conversation-system-clear-at-2026-08-21"`

  - `"compact-2026-09-04"`

  - `"inline-tools-2026-09-15"`

  - `"mcp-client-2026-09-15"`

  - `"ce-plugins-2026-09-01"`

  - `"spend-limit-reads-2026-09-26"`

  - `"telemetry-destinations-2026-08-11"`

  - `"webhooks-2026-10-07"`

  - `"admin-user-sign-out-2026-10-08"`

  - `"message-threads-2026-08-12"`

  - `"analytics-usage-cost-2026-08-24"`

  - `"experimental-claude-tag-2026-10-21"`

  - `"admin-ip-allowlist-2026-10-22"`

  - `"ce-claude-code-managed-settings-2026-10-06"`

  - `"ce-connectors-2026-09-16"`

  - `"ce-project-tags-2026-10-09"`

  - `"efs-2026-10-01"`

  - `"google-managed-data-controls-2026-09-01"`

  - `"mcp-client-2026-11-21"`

  - `"platform-efs-attestation-2026-11-05"`

  - `"resumption-2026-10-08"`

  - `"thinking-display-titles-2026-12-01"`

  - `"user-profiles-billing-2026-10-01"`

## Returns

- `data: array of BetaClaudeTagBundleCredential`

  Credentials on this page, newest first.

  - `type: "bundle_credential"`

  - `id: string`

    The credential's identifier. Starts with `apc_`.

  - `allowed_hosts: array of string`

    The hosts the credential is sent to. An entry is a hostname, or `*.` followed by a domain, which covers the hosts under that domain and not the domain itself. Never empty.

  - `auth: BetaClaudeTagBundleCredentialAuth`

    How the credential authenticates.

    - `BetaClaudeTagBundleCredentialBearerAuth object`

      The credential sends fixed headers.

      - `type: "bearer"`

      - `headers: array of BetaClaudeTagBundleCredentialHeader`

        The headers it sends. Their values are never returned.

        - `name: string`

          The header's name.

    - `BetaClaudeTagBundleCredentialBasicAuth object`

      The credential sends a username and password by HTTP Basic authentication. Neither is returned.

      - `type: "basic"`

    - `BetaClaudeTagBundleCredentialAnthropicOIDCAuth object`

      A credential of the type `anthropic_oidc`, which is managed in claude.ai.

      - `type: "anthropic_oidc"`

    - `BetaClaudeTagBundleCredentialAWSSigV4Auth object`

      A credential of the type `aws_sigv4`, which is managed in claude.ai.

      - `type: "aws_sigv4"`

    - `BetaClaudeTagBundleCredentialBodyParamAuth object`

      A credential of the type `body_param`, which is managed in claude.ai.

      - `type: "body_param"`

    - `BetaClaudeTagBundleCredentialGCPServiceAccountKeyAuth object`

      An access token that Claude Tag gets with a Google Cloud service-account key.

      - `type: "gcp_service_account_key"`

      - `scope: string`

        The scope of its access tokens.

      - `subject: string or null`

        The email address of the Google Workspace user it acts as. Null when it acts as the service account.

    - `BetaClaudeTagBundleCredentialMCPOAuthAuth object`

      A credential of the type `mcp_oauth`, which is managed in claude.ai.

      - `type: "mcp_oauth"`

    - `BetaClaudeTagBundleCredentialOAuth2AuthorizationCodeAuth object`

      A credential of the type `oauth2_authorization_code`, which is managed in claude.ai.

      - `type: "oauth2_authorization_code"`

    - `BetaClaudeTagBundleCredentialOAuth2ClientCredentialsAuth object`

      A credential of the type `oauth2_client_credentials`, which is managed in claude.ai.

      - `type: "oauth2_client_credentials"`

    - `BetaClaudeTagBundleCredentialOAuth2JWTBearerAuth object`

      An access token that Claude Tag gets with a signed JWT (RFC 7523).

      - `type: "oauth2_jwt_bearer"`

      - `audience: string`

        The JWT's `aud` claim.

      - `issuer: string`

        The JWT's `iss` claim.

      - `jwt_lifetime_seconds: number`

        How many seconds each JWT is valid.

        format: int32

      - `scope: string or null`

        The JWT's `scope` claim. Null when it has none.

      - `subject: string or null`

        The JWT's `sub` claim. Null when it has none.

      - `token_endpoint: string`

        The URL that exchanges the JWT for an access token.

    - `BetaClaudeTagBundleCredentialGCPIAPAuth object`

      A credential of the type `gcp_iap`, which is managed in claude.ai.

      - `type: "gcp_iap"`

  - `bundle_id: string`

    The Bundle's identifier. Starts with `capp_`.

  - `created_at: string`

    Time the credential was created.

    format: date-time

  - `display_name: string`

    The credential's name. Always set.

  - `last_used_at: string or null`

    Time the credential was last sent. Null when it never was. It can trail the last use.

    format: date-time

  - `path_prefixes: array of string or null`

    The starts of the paths the credential is sent to. Empty when every path is allowed. Null when `read_only` is true.

  - `read_only: boolean`

    True when this API cannot update or delete the credential. A person changes it in claude.ai.

  - `updated_at: string`

    Time of the last change to the credential.

    format: date-time

- `next_page: string or null`

  Cursor for the next page. Null on the last page.

## Errors

Any method can also return the general [HTTP errors](https://platform.claude.com/docs/en/api/errors?sdk=http).

Each code below is the value of `error.details.error_code` in the response body.

- `api_key_scope_missing` (HTTP status 403)

  The API key lacks the scope the request needs: `read:claude_tag` for a read, `write:claude_tag` for a change.

- `claude_tag_writes_not_enabled` (HTTP status 403)

  Changes through the Claude Tag API are not enabled for the organization.

- `compliance_configuration_restricted` (HTTP status 403)

  The organization's compliance configuration does not let Claude Tag store anything new.

- `organization_level_scoped_api_key_required` (HTTP status 403)

  The credential is not a scoped API key that is bound at the organization level.

## Example

```bash
curl https://api.anthropic.com/v1/organizations/claude_tag/bundles/$BUNDLE_ID/credentials \
    -H 'anthropic-version: 2026-10-21' \
    -H 'anthropic-beta: experimental-claude-tag-2026-10-21' \
    -H "Authorization: Bearer $ANTHROPIC_API_KEY"
```

### Response (200)

```json
{
  "data": [
    {
      "id": "apc_01SvpyRQK3nN6eH9uhRA7n1q",
      "allowed_hosts": [
        "api.example.com"
      ],
      "auth": {
        "headers": [
          {
            "name": "Authorization"
          }
        ],
        "type": "bearer"
      },
      "bundle_id": "capp_011CZkZjLP1cWxj5EtMmdgbq",
      "created_at": "2026-12-09T18:00:00Z",
      "display_name": "Internal billing API",
      "last_used_at": null,
      "path_prefixes": [
        "/api/v1/"
      ],
      "read_only": false,
      "type": "bundle_credential",
      "updated_at": "2026-12-09T18:00:00Z"
    }
  ],
  "next_page": "next_page"
}
```