---
title: List Bundle Domains
url: https://platform.claude.com/docs/en/api/beta/organization/claude_tag/bundles/domains/list
---

# List Bundle Domains

**GET** `/v1/organizations/claude_tag/bundles/{bundle_id}/domains`

List the hosts that a Bundle allows or blocks, newest first by `created_at`.

## Path parameters

- `bundle_id: string`

  The Bundle's identifier, starting with `capp_`.

## Query parameters

- `limit: optional number`

  Number of items to return per page, between 1 and 100. Defaults to 20.

  format: int32, maximum: 100

- `page: optional string`

  Opaque cursor from a previous response's `next_page`.

## Headers

- `"anthropic-version": optional string`

  The version of the Claude API you want to use.

  Read more about versioning and our version history [here](https://platform.claude.com/docs/en/api/versioning?sdk=http).

- `"anthropic-beta": optional array of AnthropicBeta`

  This endpoint is in beta: requests must send `experimental-claude-tag-2026-10-21` in this header.

  - `string`

  - `"computer-use-2024-10-22"`

  - `"computer-use-2025-01-24"`

  - `"output-128k-2025-02-19"`

  - `"mcp-client-2025-04-04"`

  - `"mcp-client-2025-11-20"`

  - `"dev-full-thinking-2025-05-14"`

  - `"interleaved-thinking-2025-05-14"`

  - `"code-execution-2025-05-22"`

  - `"context-1m-2025-08-07"`

  - `"context-management-2025-06-27"`

  - `"model-context-window-exceeded-2025-08-26"`

  - `"fast-mode-2026-02-01"`

  - `"output-300k-2026-03-24"`

  - `"user-profiles-2026-03-24"`

  - `"user-profiles-2026-08-18"`

  - `"user-profiles-2026-09-04"`

  - `"advisor-tool-2026-03-01"`

  - `"managed-agents-2026-04-01"`

  - `"dreaming-2026-04-21"`

  - `"thinking-token-count-2026-05-13"`

  - `"server-side-fallback-2026-06-01"`

  - `"server-side-fallback-2026-07-01"`

  - `"fallback-credit-2026-06-01"`

  - `"fallback-credit-2026-07-01"`

  - `"agent-memory-2026-07-22"`

  - `"mid-conversation-tool-changes-2026-07-01"`

  - `"compact-2026-01-12"`

  - `"computer-use-2025-11-24"`

  - `"mcp-tunnels-2026-06-22"`

  - `"structured-outputs-2025-11-13"`

  - `"task-budgets-2026-03-13"`

  - `"thinking-display-updates-2026-08-18"`

  - `"mid-conversation-output-config-2026-07-01"`

  - `"thinking-binding-controls-2026-08-01"`

  - `"mid-conversation-system-clear-at-2026-08-21"`

  - `"compact-2026-09-04"`

  - `"inline-tools-2026-09-15"`

  - `"mcp-client-2026-09-15"`

  - `"ce-plugins-2026-09-01"`

  - `"spend-limit-reads-2026-09-26"`

  - `"telemetry-destinations-2026-08-11"`

  - `"webhooks-2026-10-07"`

  - `"admin-user-sign-out-2026-10-08"`

  - `"message-threads-2026-08-12"`

  - `"analytics-usage-cost-2026-08-24"`

  - `"experimental-claude-tag-2026-10-21"`

  - `"admin-ip-allowlist-2026-10-22"`

  - `"ce-claude-code-managed-settings-2026-10-06"`

  - `"ce-connectors-2026-09-16"`

  - `"ce-project-tags-2026-10-09"`

  - `"efs-2026-10-01"`

  - `"google-managed-data-controls-2026-09-01"`

  - `"mcp-client-2026-11-21"`

  - `"platform-efs-attestation-2026-11-05"`

  - `"resumption-2026-10-08"`

  - `"thinking-display-titles-2026-12-01"`

  - `"user-profiles-billing-2026-10-01"`

## Returns

- `data: array of BetaClaudeTagBundleDomain`

  Bundle Domains on this page, newest first.

  - `type: "bundle_domain"`

  - `id: string`

    The Bundle Domain's identifier. Starts with `apr_`.

  - `action: BetaClaudeTagBundleDomainAction`

    What happens to those requests.

    - `BetaClaudeTagBundleDomainAllow object`

      Let the requests through.

      - `type: "allow"`

    - `BetaClaudeTagBundleDomainBlock object`

      Refuse the requests.

      - `type: "block"`

  - `bundle_id: string`

    The Bundle's identifier. Starts with `capp_`.

  - `created_at: string`

    Time the Bundle Domain was created.

    format: date-time

  - `match: BetaClaudeTagBundleDomainMatch`

    The requests it covers.

    - `condition: string or null`

      A CEL expression that the requests also fit. Null when there is none. This API cannot set it.

    - `hosts: array of string`

      The hosts. An entry is a hostname, or `*.` followed by a domain, which covers the hosts under that domain and not the domain itself. `["*"]` covers every host. Never empty.

    - `methods: array of BetaClaudeTagBundleDomainMethod or null`

      The HTTP methods. Null for every method.

      - `"GET"`

      - `"HEAD"`

      - `"POST"`

      - `"PUT"`

      - `"PATCH"`

      - `"DELETE"`

      - `"OPTIONS"`

    - `path_patterns: array of string or null`

      RE2 regular expressions for the paths. Null for every path.

    - `ports: array of number or null`

      The ports. Null for every port.

  - `read_only: boolean`

    True when this API cannot update or delete the Bundle Domain.

  - `updated_at: string`

    Time of the last change to the Bundle Domain.

    format: date-time

- `next_page: string or null`

  Cursor for the next page. Null on the last page.

## Errors

Any method can also return the general [HTTP errors](https://platform.claude.com/docs/en/api/errors?sdk=http).

Each code below is the value of `error.details.error_code` in the response body.

- `api_key_scope_missing` (HTTP status 403)

  The API key lacks the scope the request needs: `read:claude_tag` for a read, `write:claude_tag` for a change.

- `claude_tag_writes_not_enabled` (HTTP status 403)

  Changes through the Claude Tag API are not enabled for the organization.

- `compliance_configuration_restricted` (HTTP status 403)

  The organization's compliance configuration does not let Claude Tag store anything new.

- `organization_level_scoped_api_key_required` (HTTP status 403)

  The credential is not a scoped API key that is bound at the organization level.

## Example

```bash
curl https://api.anthropic.com/v1/organizations/claude_tag/bundles/$BUNDLE_ID/domains \
    -H 'anthropic-version: 2026-10-21' \
    -H 'anthropic-beta: experimental-claude-tag-2026-10-21' \
    -H "Authorization: Bearer $ANTHROPIC_API_KEY"
```

### Response (200)

```json
{
  "data": [
    {
      "id": "apr_01SvpyRQK3nN6eH9uhRA7n1q",
      "action": {
        "type": "allow"
      },
      "bundle_id": "capp_011CZkZjLP1cWxj5EtMmdgbq",
      "created_at": "2026-12-01T17:00:00Z",
      "match": {
        "condition": null,
        "hosts": [
          "example.com"
        ],
        "methods": [
          "GET",
          "HEAD",
          "OPTIONS"
        ],
        "path_patterns": [
          "^/docs(/|$)"
        ],
        "ports": [
          443
        ]
      },
      "read_only": false,
      "type": "bundle_domain",
      "updated_at": "2026-12-01T17:00:00Z"
    }
  ],
  "next_page": "next_page"
}
```