---
title: List Bundle Targets
url: https://platform.claude.com/docs/en/api/beta/organization/claude_tag/bundles/targets/list
---

# List Bundle Targets

**GET** `/v1/organizations/claude_tag/bundles/{bundle_id}/targets`

List the Slack channels and Slack workspaces a Bundle is attached to, newest first by `created_at`. Only channels and workspaces the organization owns are listed; a Bundle that is attached to anything else has no Bundle Target for it.

## Path parameters

- `bundle_id: string`

  The Bundle's identifier, starting with `capp_`.

## Query parameters

- `limit: optional number`

  Number of items to return per page, between 1 and 100. Defaults to 20.

  format: int32, maximum: 100

- `page: optional string`

  Opaque cursor from a previous response's `next_page`.

## Headers

- `"anthropic-version": optional string`

  The version of the Claude API you want to use.

  Read more about versioning and our version history [here](https://platform.claude.com/docs/en/api/versioning?sdk=http).

- `"anthropic-beta": optional array of AnthropicBeta`

  This endpoint is in beta: requests must send `experimental-claude-tag-2026-10-21` in this header.

  - `string`

  - `"computer-use-2024-10-22"`

  - `"computer-use-2025-01-24"`

  - `"output-128k-2025-02-19"`

  - `"mcp-client-2025-04-04"`

  - `"mcp-client-2025-11-20"`

  - `"dev-full-thinking-2025-05-14"`

  - `"interleaved-thinking-2025-05-14"`

  - `"code-execution-2025-05-22"`

  - `"context-1m-2025-08-07"`

  - `"context-management-2025-06-27"`

  - `"model-context-window-exceeded-2025-08-26"`

  - `"fast-mode-2026-02-01"`

  - `"output-300k-2026-03-24"`

  - `"user-profiles-2026-03-24"`

  - `"user-profiles-2026-08-18"`

  - `"user-profiles-2026-09-04"`

  - `"advisor-tool-2026-03-01"`

  - `"managed-agents-2026-04-01"`

  - `"dreaming-2026-04-21"`

  - `"thinking-token-count-2026-05-13"`

  - `"server-side-fallback-2026-06-01"`

  - `"server-side-fallback-2026-07-01"`

  - `"fallback-credit-2026-06-01"`

  - `"fallback-credit-2026-07-01"`

  - `"agent-memory-2026-07-22"`

  - `"mid-conversation-tool-changes-2026-07-01"`

  - `"compact-2026-01-12"`

  - `"computer-use-2025-11-24"`

  - `"mcp-tunnels-2026-06-22"`

  - `"structured-outputs-2025-11-13"`

  - `"task-budgets-2026-03-13"`

  - `"thinking-display-updates-2026-08-18"`

  - `"mid-conversation-output-config-2026-07-01"`

  - `"thinking-binding-controls-2026-08-01"`

  - `"mid-conversation-system-clear-at-2026-08-21"`

  - `"compact-2026-09-04"`

  - `"inline-tools-2026-09-15"`

  - `"mcp-client-2026-09-15"`

  - `"ce-plugins-2026-09-01"`

  - `"spend-limit-reads-2026-09-26"`

  - `"telemetry-destinations-2026-08-11"`

  - `"webhooks-2026-10-07"`

  - `"admin-user-sign-out-2026-10-08"`

  - `"message-threads-2026-08-12"`

  - `"analytics-usage-cost-2026-08-24"`

  - `"experimental-claude-tag-2026-10-21"`

  - `"admin-ip-allowlist-2026-10-22"`

  - `"ce-claude-code-managed-settings-2026-10-06"`

  - `"ce-connectors-2026-09-16"`

  - `"ce-project-tags-2026-10-09"`

  - `"efs-2026-10-01"`

  - `"google-managed-data-controls-2026-09-01"`

  - `"mcp-client-2026-11-21"`

  - `"platform-efs-attestation-2026-11-05"`

  - `"resumption-2026-10-08"`

  - `"thinking-display-titles-2026-12-01"`

  - `"user-profiles-billing-2026-10-01"`

## Returns

- `data: array of BetaClaudeTagBundleTarget`

  Bundle Targets on this page, newest first.

  - `BetaClaudeTagSlackChannelBundleTarget object`

    One Bundle attached to one Slack channel. The Bundle can be used in that channel only.

    - `type: "slack_channel"`

    - `id: string`

      The Bundle Target's identifier. Starts with `btgt_`. No two Bundle Targets have the same one, and the same Bundle and target always give the same one, also after a detach and a new attach. It is opaque.

    - `created_at: string`

      Time the Bundle was attached.

      format: date-time

    - `slack_channel_id: string`

      The identifier of the Slack channel the Bundle is attached to, starting with `slch_`. It is the channel object's `id`, not Slack's `channel_id`.

  - `BetaClaudeTagSlackWorkspaceBundleTarget object`

    One Bundle attached to one Slack workspace. The Bundle can be used in the workspace and in every channel in it.

    - `type: "slack_workspace"`

    - `id: string`

      The Bundle Target's identifier. Starts with `btgt_`. No two Bundle Targets have the same one, and the same Bundle and target always give the same one, also after a detach and a new attach. It is opaque.

    - `created_at: string`

      Time the Bundle was attached.

      format: date-time

    - `slack_workspace_id: string`

      The identifier of the Slack workspace the Bundle is attached to, starting with `slws_`.

- `next_page: string or null`

  Cursor for the next page. Null on the last page.

## Errors

Any method can also return the general [HTTP errors](https://platform.claude.com/docs/en/api/errors?sdk=http).

Each code below is the value of `error.details.error_code` in the response body.

- `api_key_scope_missing` (HTTP status 403)

  The API key lacks the scope the request needs: `read:claude_tag` for a read, `write:claude_tag` for a change.

- `claude_tag_writes_not_enabled` (HTTP status 403)

  Changes through the Claude Tag API are not enabled for the organization.

- `compliance_configuration_restricted` (HTTP status 403)

  The organization's compliance configuration does not let Claude Tag store anything new.

- `organization_level_scoped_api_key_required` (HTTP status 403)

  The credential is not a scoped API key that is bound at the organization level.

## Example

```bash
curl https://api.anthropic.com/v1/organizations/claude_tag/bundles/$BUNDLE_ID/targets \
    -H 'anthropic-version: 2026-10-21' \
    -H 'anthropic-beta: experimental-claude-tag-2026-10-21' \
    -H "Authorization: Bearer $ANTHROPIC_API_KEY"
```

### Response (200)

```json
{
  "data": [
    {
      "id": "id",
      "created_at": "2019-12-27T18:11:19.117Z",
      "slack_channel_id": "slack_channel_id",
      "type": "slack_channel"
    }
  ],
  "next_page": "next_page"
}
```