---
title: List Bundles
url: https://platform.claude.com/docs/en/api/beta/organization/claude_tag/bundles/list
---

# List Bundles

**GET** `/v1/organizations/claude_tag/bundles`

List the organization's Bundles, newest first by `created_at`. A Bundle that Claude Tag manages for itself is not listed.

## Query parameters

- `limit: optional number`

  Number of items to return per page, between 1 and 100. Defaults to 20.

  format: int32, maximum: 100

- `page: optional string`

  Opaque cursor from a previous response's `next_page`.

## Headers

- `"anthropic-version": optional string`

  The version of the Claude API you want to use.

  Read more about versioning and our version history [here](https://platform.claude.com/docs/en/api/versioning?sdk=http).

- `"anthropic-beta": optional array of AnthropicBeta`

  This endpoint is in beta: requests must send `experimental-claude-tag-2026-10-21` in this header.

  - `string`

  - `"computer-use-2024-10-22"`

  - `"computer-use-2025-01-24"`

  - `"output-128k-2025-02-19"`

  - `"mcp-client-2025-04-04"`

  - `"mcp-client-2025-11-20"`

  - `"dev-full-thinking-2025-05-14"`

  - `"interleaved-thinking-2025-05-14"`

  - `"code-execution-2025-05-22"`

  - `"context-1m-2025-08-07"`

  - `"context-management-2025-06-27"`

  - `"model-context-window-exceeded-2025-08-26"`

  - `"fast-mode-2026-02-01"`

  - `"output-300k-2026-03-24"`

  - `"user-profiles-2026-03-24"`

  - `"user-profiles-2026-08-18"`

  - `"user-profiles-2026-09-04"`

  - `"advisor-tool-2026-03-01"`

  - `"managed-agents-2026-04-01"`

  - `"dreaming-2026-04-21"`

  - `"thinking-token-count-2026-05-13"`

  - `"server-side-fallback-2026-06-01"`

  - `"server-side-fallback-2026-07-01"`

  - `"fallback-credit-2026-06-01"`

  - `"fallback-credit-2026-07-01"`

  - `"agent-memory-2026-07-22"`

  - `"mid-conversation-tool-changes-2026-07-01"`

  - `"compact-2026-01-12"`

  - `"computer-use-2025-11-24"`

  - `"mcp-tunnels-2026-06-22"`

  - `"structured-outputs-2025-11-13"`

  - `"task-budgets-2026-03-13"`

  - `"thinking-display-updates-2026-08-18"`

  - `"mid-conversation-output-config-2026-07-01"`

  - `"thinking-binding-controls-2026-08-01"`

  - `"mid-conversation-system-clear-at-2026-08-21"`

  - `"compact-2026-09-04"`

  - `"inline-tools-2026-09-15"`

  - `"mcp-client-2026-09-15"`

  - `"ce-plugins-2026-09-01"`

  - `"spend-limit-reads-2026-09-26"`

  - `"telemetry-destinations-2026-08-11"`

  - `"webhooks-2026-10-07"`

  - `"admin-user-sign-out-2026-10-08"`

  - `"message-threads-2026-08-12"`

  - `"analytics-usage-cost-2026-08-24"`

  - `"experimental-claude-tag-2026-10-21"`

  - `"admin-ip-allowlist-2026-10-22"`

  - `"ce-claude-code-managed-settings-2026-10-06"`

  - `"ce-connectors-2026-09-16"`

  - `"ce-project-tags-2026-10-09"`

  - `"efs-2026-10-01"`

  - `"google-managed-data-controls-2026-09-01"`

  - `"mcp-client-2026-11-21"`

  - `"platform-efs-attestation-2026-11-05"`

  - `"resumption-2026-10-08"`

  - `"thinking-display-titles-2026-12-01"`

  - `"user-profiles-billing-2026-10-01"`

## Returns

- `data: array of BetaClaudeTagBundle`

  Bundles on this page, newest first.

  - `type: "bundle"`

  - `id: string`

    The Bundle's identifier. Starts with `capp_`.

  - `created_at: string`

    Time the Bundle was created.

    format: date-time

  - `description: string or null`

    What the Bundle is for. Null when it has none.

  - `display_name: string`

    The Bundle's name. Always set.

  - `instructions: string or null`

    Instructions for Claude, added to the instructions of every session that can use the Bundle. Null when it has none.

  - `updated_at: string`

    Time of the last change to the Bundle.

    format: date-time

- `next_page: string or null`

  Cursor for the next page. Null on the last page.

## Errors

Any method can also return the general [HTTP errors](https://platform.claude.com/docs/en/api/errors?sdk=http).

Each code below is the value of `error.details.error_code` in the response body.

- `api_key_scope_missing` (HTTP status 403)

  The API key lacks the scope the request needs: `read:claude_tag` for a read, `write:claude_tag` for a change.

- `claude_tag_writes_not_enabled` (HTTP status 403)

  Changes through the Claude Tag API are not enabled for the organization.

- `compliance_configuration_restricted` (HTTP status 403)

  The organization's compliance configuration does not let Claude Tag store anything new.

- `organization_level_scoped_api_key_required` (HTTP status 403)

  The credential is not a scoped API key that is bound at the organization level.

## Example

```bash
curl https://api.anthropic.com/v1/organizations/claude_tag/bundles \
    -H 'anthropic-version: 2026-10-21' \
    -H 'anthropic-beta: experimental-claude-tag-2026-10-21' \
    -H "Authorization: Bearer $ANTHROPIC_API_KEY"
```

### Response (200)

```json
{
  "data": [
    {
      "id": "id",
      "created_at": "2019-12-27T18:11:19.117Z",
      "description": "description",
      "display_name": "display_name",
      "instructions": "instructions",
      "type": "bundle",
      "updated_at": "2019-12-27T18:11:19.117Z"
    }
  ],
  "next_page": "next_page"
}
```