---
title: List Connector RBAC Roles
url: https://platform.claude.com/docs/en/api/beta/organization/connectors/rbac_roles/list
---

# List Connector RBAC Roles

**GET** `/v1/organizations/connectors/{connector_id}/rbac_roles`

List what each of the organization's RBAC Roles grants for one Connector.

There is one entry per RBAC Role the organization has, whether or not the role grants
the connector, in the order the List RBAC Roles endpoint returns the roles. RBAC Roles
limit only members whose organization role is `managed`. Such a member may use the
connector when any RBAC Role they hold grants it, and the Connector's `enabled` switch
and `tool_policies` still apply. An organization with no RBAC Roles gets an empty
list. Read a role's `display_name` with the Get RBAC Role endpoint, which needs its
own scopes.

An entry's `permission` is `unknown` when this endpoint did not determine that role's
access, because the role holds more permissions than this endpoint reads or was no
longer found when its permissions were read. Do not read `unknown` as `blocked`. Read
the page again, and if the value persists, list that role's permissions with the List
RBAC Role Permissions endpoint, which needs one of its own scopes, such as
`read:org_audit`.

**Accepted credentials:** an Admin API key with the `read:connectors` or `read:org_audit` scope, or a Compliance Access Key with the `read:compliance_org_data` scope. That scope is accepted only while the Compliance API is enabled.

Every request must include the beta header `anthropic-beta: ce-connectors-2026-09-16`. A request without it returns `404`, exactly as if the endpoint did not exist. The Connectors API is in beta and is available to Claude Enterprise organizations only. It is not available to Claude Platform (Claude Console) organizations, or to organizations with HIPAA readiness enabled.

## Path parameters

- `connector_id: string`

  ID of the Connector (prefixed `mcpsrv_`).

## Query parameters

- `limit: optional number`

  Page size; default 20, max 100.

  default: 20, minimum: 1, maximum: 100

- `organization_id: optional string`

  For a `read:compliance_org_data` or `read:org_audit` key created for all of a parent organization's linked organizations: a child organization of that parent to read instead of the organization the key was created in, given as the organization's UUID or its `org_`-prefixed ID. A value that is neither returns a 400; an organization that is not a child of the key's parent, or where the Connectors API is not available, returns a 404. Any other key may pass only its own organization's ID here; another organization returns a 404. A key with no organization of its own must always pass `organization_id`.

- `page: optional string`

  Opaque cursor from a previous response's `next_page`.

## Headers

- `"anthropic-beta": array of AnthropicBeta`

  This endpoint is in beta: requests must send `ce-connectors-2026-09-16` in this header.

  - `string`

  - `"computer-use-2024-10-22"`

  - `"computer-use-2025-01-24"`

  - `"output-128k-2025-02-19"`

  - `"mcp-client-2025-04-04"`

  - `"mcp-client-2025-11-20"`

  - `"dev-full-thinking-2025-05-14"`

  - `"interleaved-thinking-2025-05-14"`

  - `"code-execution-2025-05-22"`

  - `"context-1m-2025-08-07"`

  - `"context-management-2025-06-27"`

  - `"model-context-window-exceeded-2025-08-26"`

  - `"fast-mode-2026-02-01"`

  - `"output-300k-2026-03-24"`

  - `"user-profiles-2026-03-24"`

  - `"user-profiles-2026-08-18"`

  - `"user-profiles-2026-09-04"`

  - `"advisor-tool-2026-03-01"`

  - `"managed-agents-2026-04-01"`

  - `"dreaming-2026-04-21"`

  - `"thinking-token-count-2026-05-13"`

  - `"server-side-fallback-2026-06-01"`

  - `"server-side-fallback-2026-07-01"`

  - `"fallback-credit-2026-06-01"`

  - `"fallback-credit-2026-07-01"`

  - `"agent-memory-2026-07-22"`

  - `"mid-conversation-tool-changes-2026-07-01"`

  - `"compact-2026-01-12"`

  - `"computer-use-2025-11-24"`

  - `"mcp-tunnels-2026-06-22"`

  - `"structured-outputs-2025-11-13"`

  - `"task-budgets-2026-03-13"`

  - `"thinking-display-updates-2026-08-18"`

  - `"mid-conversation-output-config-2026-07-01"`

  - `"thinking-binding-controls-2026-08-01"`

  - `"mid-conversation-system-clear-at-2026-08-21"`

  - `"compact-2026-09-04"`

  - `"inline-tools-2026-09-15"`

  - `"mcp-client-2026-09-15"`

  - `"ce-plugins-2026-09-01"`

  - `"spend-limit-reads-2026-09-26"`

  - `"telemetry-destinations-2026-08-11"`

  - `"webhooks-2026-10-07"`

  - `"admin-user-sign-out-2026-10-08"`

  - `"message-threads-2026-08-12"`

  - `"analytics-usage-cost-2026-08-24"`

  - `"experimental-claude-tag-2026-10-21"`

  - `"admin-ip-allowlist-2026-10-22"`

  - `"ce-claude-code-managed-settings-2026-10-06"`

  - `"ce-connectors-2026-09-16"`

  - `"ce-project-tags-2026-10-09"`

  - `"efs-2026-10-01"`

  - `"google-managed-data-controls-2026-09-01"`

  - `"mcp-client-2026-11-21"`

  - `"platform-efs-attestation-2026-11-05"`

  - `"resumption-2026-10-08"`

  - `"thinking-display-titles-2026-12-01"`

  - `"user-profiles-billing-2026-10-01"`

## Returns

- `data: array of BetaConnectorRBACRole`

  - `type: "connector_rbac_role"`

    Object type. Always `connector_rbac_role`.

    default: connector_rbac_role

  - `connector_id: string`

    Tagged ID of the connector (`mcpsrv_` prefix).

  - `granted_via: "all_connectors" or "connector" or null`

    null when `permission` is `blocked` or `unknown`; otherwise `connector` when a tool-access grant of the role is on this connector or one of its tools, and `all_connectors` when only the role's grant on all connectors grants it. It says where a grant exists, not which grant set the level.

    - `"all_connectors"`

    - `"connector"`

  - `permission: "allow" or "ask" or "blocked" or 2 more`

    `allow` (members need not approve each tool call), `ask` (members approve tool calls), `blocked` (the role does not grant the connector), `custom` (the role grants some of the connector's tools individually) or `unknown` (this endpoint did not read the role's grants, because the role holds more permissions than this endpoint reads or was no longer found when its grants were read; list them with the List RBAC Role Permissions endpoint).

    - `"allow"`

    - `"ask"`

    - `"blocked"`

    - `"custom"`

    - `"unknown"`

  - `rbac_role_id: string`

    Tagged ID of the RBAC Role (`rbac_role_` prefix), as the RBAC Roles endpoints list it.

- `next_page: string or null`

  Token to provide in as `page` in the subsequent request to retrieve the next page of data.

## Example

```bash
curl https://api.anthropic.com/v1/organizations/connectors/$CONNECTOR_ID/rbac_roles \
    -H 'anthropic-version: 2026-10-21' \
    -H 'anthropic-beta: ce-connectors-2026-09-16' \
    -H "Authorization: Bearer $ANTHROPIC_API_KEY"
```

### Response (200)

```json
{
  "data": [
    {
      "connector_id": "connector_id",
      "granted_via": "all_connectors",
      "permission": "allow",
      "rbac_role_id": "rbac_role_id",
      "type": "connector_rbac_role"
    }
  ],
  "next_page": "next_page"
}
```