---
title: List Connector Request Blocks
url: https://platform.claude.com/docs/en/api/beta/organization/connector_request_blocks/list
---

# List Connector Request Blocks

**GET** `/v1/organizations/connector_request_blocks`

List the organization's Connector Request Blocks, the most recently set first.

A Connector Request Block stops the organization's members from asking for one directory
connector in claude.ai. It is identified by `directory_connector.id` and has no ID of
its own. A block is set with the Set Connector Request Block endpoint, by denying a
Connector Request with `block`, or by an owner who declines the connector with a block
in claude.ai, and it does not expire. It is removed with the Delete Connector Request
Block endpoint, by approving the connector's Connector Request, or when an owner enables
the connector in claude.ai. A block can exist for a connector that nobody asked for,
and is independent of a Connector Request's `status`.

**Accepted credentials:** an Admin API key with the `read:connectors` or `read:org_audit` scope, or a Compliance Access Key with the `read:compliance_org_data` scope. That scope is accepted only while the Compliance API is enabled.

Every request must include the beta header `anthropic-beta: ce-connectors-2026-09-16`. A request without it returns `404`, exactly as if the endpoint did not exist. The Connectors API is in beta and is available to Claude Enterprise organizations only. It is not available to Claude Platform (Claude Console) organizations, or to organizations with HIPAA readiness enabled.

## Query parameters

- `limit: optional number`

  Page size; default 20, max 1000.

  default: 20, minimum: 1, maximum: 1000

- `organization_id: optional string`

  For a `read:compliance_org_data` or `read:org_audit` key created for all of a parent organization's linked organizations: a child organization of that parent to read instead of the organization the key was created in, given as the organization's UUID or its `org_`-prefixed ID. A value that is neither returns a 400; an organization that is not a child of the key's parent, or where the Connectors API is not available, returns a 404. Any other key may pass only its own organization's ID here; another organization returns a 404. A key with no organization of its own must always pass `organization_id`.

- `page: optional string`

  Opaque cursor from a previous response's `next_page`.

## Headers

- `"anthropic-beta": array of AnthropicBeta`

  This endpoint is in beta: requests must send `ce-connectors-2026-09-16` in this header.

  - `string`

  - `"computer-use-2024-10-22"`

  - `"computer-use-2025-01-24"`

  - `"output-128k-2025-02-19"`

  - `"mcp-client-2025-04-04"`

  - `"mcp-client-2025-11-20"`

  - `"dev-full-thinking-2025-05-14"`

  - `"interleaved-thinking-2025-05-14"`

  - `"code-execution-2025-05-22"`

  - `"context-1m-2025-08-07"`

  - `"context-management-2025-06-27"`

  - `"model-context-window-exceeded-2025-08-26"`

  - `"fast-mode-2026-02-01"`

  - `"output-300k-2026-03-24"`

  - `"user-profiles-2026-03-24"`

  - `"user-profiles-2026-08-18"`

  - `"user-profiles-2026-09-04"`

  - `"advisor-tool-2026-03-01"`

  - `"managed-agents-2026-04-01"`

  - `"dreaming-2026-04-21"`

  - `"thinking-token-count-2026-05-13"`

  - `"server-side-fallback-2026-06-01"`

  - `"server-side-fallback-2026-07-01"`

  - `"fallback-credit-2026-06-01"`

  - `"fallback-credit-2026-07-01"`

  - `"agent-memory-2026-07-22"`

  - `"mid-conversation-tool-changes-2026-07-01"`

  - `"compact-2026-01-12"`

  - `"computer-use-2025-11-24"`

  - `"mcp-tunnels-2026-06-22"`

  - `"structured-outputs-2025-11-13"`

  - `"task-budgets-2026-03-13"`

  - `"thinking-display-updates-2026-08-18"`

  - `"mid-conversation-output-config-2026-07-01"`

  - `"thinking-binding-controls-2026-08-01"`

  - `"mid-conversation-system-clear-at-2026-08-21"`

  - `"compact-2026-09-04"`

  - `"inline-tools-2026-09-15"`

  - `"mcp-client-2026-09-15"`

  - `"ce-plugins-2026-09-01"`

  - `"spend-limit-reads-2026-09-26"`

  - `"telemetry-destinations-2026-08-11"`

  - `"webhooks-2026-10-07"`

  - `"admin-user-sign-out-2026-10-08"`

  - `"message-threads-2026-08-12"`

  - `"analytics-usage-cost-2026-08-24"`

  - `"experimental-claude-tag-2026-10-21"`

  - `"admin-ip-allowlist-2026-10-22"`

  - `"ce-claude-code-managed-settings-2026-10-06"`

  - `"ce-connectors-2026-09-16"`

  - `"ce-project-tags-2026-10-09"`

  - `"efs-2026-10-01"`

  - `"google-managed-data-controls-2026-09-01"`

  - `"mcp-client-2026-11-21"`

  - `"platform-efs-attestation-2026-11-05"`

  - `"resumption-2026-10-08"`

  - `"thinking-display-titles-2026-12-01"`

  - `"user-profiles-billing-2026-10-01"`

## Returns

- `data: array of BetaConnectorRequestBlock`

  - `type: "connector_request_block"`

    Object type. Always `connector_request_block`.

    default: connector_request_block

  - `created_at: string`

    RFC 3339 datetime string: when the block was last set. Setting a block through this API when one is already present does not change it, and an owner who declines the connector with a block again in claude.ai moves it.

    format: date-time

  - `directory_connector: BetaDirectoryConnector`

    The blocked directory connector. When the connector directory does not show the listing to the organization, only `id` is set.

    - `type: "directory_connector"`

      Object type. Always `directory_connector`.

      default: directory_connector

    - `id: string`

      Tagged ID of the directory listing (`mcpd_` prefix). The same for every organization; distinct from the `mcpsrv_` ID an organization's enabled connector has.

    - `description: string or null`

      The listing's one-line description; null when the listing gives none, or once delisted.

    - `directory_url: string or null`

      The listing's page in the connector directory on claude.ai; null when the listing has no page yet, or once delisted.

    - `name: string or null`

      The listing's display name as members see it; when the directory no longer lists the connector, the name it last gave it, or null.

    - `url: string or null`

      The origin (scheme://host[:port]) of the server's URL, never its path or query; null when the listing has no fixed URL (none, or one chosen at enable time), or once delisted.

- `next_page: string or null`

  Token to provide in as `page` in the subsequent request to retrieve the next page of data.

## Example

```bash
curl https://api.anthropic.com/v1/organizations/connector_request_blocks \
    -H 'anthropic-version: 2026-10-21' \
    -H 'anthropic-beta: ce-connectors-2026-09-16' \
    -H "Authorization: Bearer $ANTHROPIC_API_KEY"
```

### Response (200)

```json
{
  "data": [
    {
      "created_at": "2019-12-27T18:11:19.117Z",
      "directory_connector": {
        "id": "id",
        "description": "description",
        "directory_url": "directory_url",
        "name": "name",
        "type": "directory_connector",
        "url": "url"
      },
      "type": "connector_request_block"
    }
  ],
  "next_page": "next_page"
}
```