---
title: List Connector Request Requesters
url: https://platform.claude.com/docs/en/api/beta/organization/connector_requests/requesters/list
---

# List Connector Request Requesters

**GET** `/v1/organizations/connector_requests/{directory_connector_id}/requesters`

List the members who asked for one directory connector, one entry per request, newest
first.

A member who asked again after a decision has one entry per request, and only current
members' requests are listed. The entries that one decision answered share its
`resolution_id`, so filter by `resolution_ids[]` to list the members one decision
answered. Returns `404` when no current member of the organization has asked for the
connector.

**Accepted credentials:** an Admin API key with the `read:connectors` or `read:org_audit` scope, or a Compliance Access Key with the `read:compliance_org_data` scope. That scope is accepted only while the Compliance API is enabled.

Every request must include the beta header `anthropic-beta: ce-connectors-2026-09-16`. A request without it returns `404`, exactly as if the endpoint did not exist. The Connectors API is in beta and is available to Claude Enterprise organizations only. It is not available to Claude Platform (Claude Console) organizations, or to organizations with HIPAA readiness enabled.

## Path parameters

- `directory_connector_id: string`

  ID of the connector's listing in the connector directory (prefixed `mcpd_`), the same ID as `directory_connector.id` on Connector Requests and Connector Request Blocks.

## Query parameters

- `"actor_ids[]": optional array of string`

  Only these members' requests (user IDs, prefixed `user_`); at most 100.

- `limit: optional number`

  Page size; default 20, max 100.

  default: 20, minimum: 1, maximum: 100

- `organization_id: optional string`

  For a `read:compliance_org_data` or `read:org_audit` key created for all of a parent organization's linked organizations: a child organization of that parent to read instead of the organization the key was created in, given as the organization's UUID or its `org_`-prefixed ID. A value that is neither returns a 400; an organization that is not a child of the key's parent, or where the Connectors API is not available, returns a 404. Any other key may pass only its own organization's ID here; another organization returns a 404. A key with no organization of its own must always pass `organization_id`.

- `page: optional string`

  Opaque cursor from a previous response's `next_page`.

- `"resolution_ids[]": optional array of string`

  Only the requests these decisions answered (`resolution_id` values, prefixed `rsln_`); at most 100.

- `"status[]": optional array of BetaConnectorRequestStatus`

  Only requests with these statuses. Omit for all.

  - `"approved"`

  - `"denied"`

  - `"pending"`

## Headers

- `"anthropic-beta": array of AnthropicBeta`

  This endpoint is in beta: requests must send `ce-connectors-2026-09-16` in this header.

  - `string`

  - `"computer-use-2024-10-22"`

  - `"computer-use-2025-01-24"`

  - `"output-128k-2025-02-19"`

  - `"mcp-client-2025-04-04"`

  - `"mcp-client-2025-11-20"`

  - `"dev-full-thinking-2025-05-14"`

  - `"interleaved-thinking-2025-05-14"`

  - `"code-execution-2025-05-22"`

  - `"context-1m-2025-08-07"`

  - `"context-management-2025-06-27"`

  - `"model-context-window-exceeded-2025-08-26"`

  - `"fast-mode-2026-02-01"`

  - `"output-300k-2026-03-24"`

  - `"user-profiles-2026-03-24"`

  - `"user-profiles-2026-08-18"`

  - `"user-profiles-2026-09-04"`

  - `"advisor-tool-2026-03-01"`

  - `"managed-agents-2026-04-01"`

  - `"dreaming-2026-04-21"`

  - `"thinking-token-count-2026-05-13"`

  - `"server-side-fallback-2026-06-01"`

  - `"server-side-fallback-2026-07-01"`

  - `"fallback-credit-2026-06-01"`

  - `"fallback-credit-2026-07-01"`

  - `"agent-memory-2026-07-22"`

  - `"mid-conversation-tool-changes-2026-07-01"`

  - `"compact-2026-01-12"`

  - `"computer-use-2025-11-24"`

  - `"mcp-tunnels-2026-06-22"`

  - `"structured-outputs-2025-11-13"`

  - `"task-budgets-2026-03-13"`

  - `"thinking-display-updates-2026-08-18"`

  - `"mid-conversation-output-config-2026-07-01"`

  - `"thinking-binding-controls-2026-08-01"`

  - `"mid-conversation-system-clear-at-2026-08-21"`

  - `"compact-2026-09-04"`

  - `"inline-tools-2026-09-15"`

  - `"mcp-client-2026-09-15"`

  - `"ce-plugins-2026-09-01"`

  - `"spend-limit-reads-2026-09-26"`

  - `"telemetry-destinations-2026-08-11"`

  - `"webhooks-2026-10-07"`

  - `"admin-user-sign-out-2026-10-08"`

  - `"message-threads-2026-08-12"`

  - `"analytics-usage-cost-2026-08-24"`

  - `"experimental-claude-tag-2026-10-21"`

  - `"admin-ip-allowlist-2026-10-22"`

  - `"ce-claude-code-managed-settings-2026-10-06"`

  - `"ce-connectors-2026-09-16"`

  - `"ce-project-tags-2026-10-09"`

  - `"efs-2026-10-01"`

  - `"google-managed-data-controls-2026-09-01"`

  - `"mcp-client-2026-11-21"`

  - `"platform-efs-attestation-2026-11-05"`

  - `"resumption-2026-10-08"`

  - `"thinking-display-titles-2026-12-01"`

  - `"user-profiles-billing-2026-10-01"`

## Returns

- `data: array of BetaConnectorRequestRequester`

  - `type: "connector_request_requester"`

    Object type. Always `connector_request_requester`.

    default: connector_request_requester

  - `actor: BetaConnectorUserActor or BetaConnectorAPIActor`

    The member who asked, as a `user_actor`.

    - `BetaConnectorUserActor object`

      A member of the organization, by identity only: their user ID, name and
      email address.

      - `type: "user_actor"`

        Actor type. Always `user_actor`.

        default: user_actor

      - `email_address: string or null`

        The member's email address; null if the account was deleted.

      - `name: string or null`

        The member's full name; null if not set or the account was deleted.

      - `user_id: string`

        Tagged ID of the user (`user_` prefix).

    - `BetaConnectorAPIActor object`

      The Admin API key that acted, identified by its ID.

      - `type: "api_actor"`

        Actor type. Always `api_actor`.

        default: api_actor

      - `api_key_id: string`

        Tagged ID of the API key (`apikey_` prefix).

  - `created_at: string`

    RFC 3339 datetime string: when the member asked.

    format: date-time

  - `directory_connector_id: string`

    The Connector Request this entry belongs to: the directory connector's ID (prefixed `mcpd_`).

  - `resolution_id: string or null`

    Identifies the decision that answered this request (prefixed `rsln_`), as on a Connector Request's `resolution_id`, and null in the same cases.

  - `resolved_at: string or null`

    RFC 3339 datetime string: when this request was decided; null while `pending`.

    format: date-time

  - `resolved_by: BetaConnectorRequestResolvedBy or null`

    Who decided this request, as on a Connector Request's `resolved_by`, and null in the same cases.

    - `BetaConnectorUserActor object`

      A member of the organization, by identity only: their user ID, name and
      email address.

    - `BetaConnectorAPIActor object`

      The Admin API key that acted, identified by its ID.

  - `status: BetaConnectorRequestStatus`

    `pending` until this request is decided, then `approved` or `denied`.

    - `"approved"`

    - `"denied"`

    - `"pending"`

- `next_page: string or null`

  Token to provide in as `page` in the subsequent request to retrieve the next page of data.

## Errors

Any method can also return the general [HTTP errors](https://platform.claude.com/docs/en/api/errors?sdk=http).

Each code below is the value of `error.details.error_code` in the response body.

- `too_many_connector_requests` (HTTP status 400)

  There are more connector requests than this endpoint can read in one call, and retrying will not help. The message says which filter, if any, narrows the call.

## Example

```bash
curl https://api.anthropic.com/v1/organizations/connector_requests/$DIRECTORY_CONNECTOR_ID/requesters \
    -H 'anthropic-version: 2026-10-21' \
    -H 'anthropic-beta: ce-connectors-2026-09-16' \
    -H "Authorization: Bearer $ANTHROPIC_API_KEY"
```

### Response (200)

```json
{
  "data": [
    {
      "actor": {
        "email_address": "email_address",
        "name": "name",
        "type": "user_actor",
        "user_id": "user_id"
      },
      "created_at": "2019-12-27T18:11:19.117Z",
      "directory_connector_id": "directory_connector_id",
      "resolution_id": "resolution_id",
      "resolved_at": "2019-12-27T18:11:19.117Z",
      "resolved_by": {
        "email_address": "email_address",
        "name": "name",
        "type": "user_actor",
        "user_id": "user_id"
      },
      "status": "approved",
      "type": "connector_request_requester"
    }
  ],
  "next_page": "next_page"
}
```