---
title: List Connector Requests
url: https://platform.claude.com/docs/en/api/beta/organization/connector_requests/list
---

# List Connector Requests

**GET** `/v1/organizations/connector_requests`

List the organization's Connector Requests, the most recently requested first.

A Connector Request gathers the requests that the organization's members make, in
claude.ai's connector directory, for one connector. There is one per directory connector
that a current member has asked for, identified by `directory_connector.id`, with no ID
of its own. Its `status` is `pending` while any member is waiting for a decision, and
otherwise reports the most recent decision, made through this API or by an owner in
claude.ai. When a member asks again after a decision, the same Connector Request
returns to `pending`. Only current members' requests count: when a member leaves,
their requests stop counting, and a Connector Request with no requester left is no
longer returned.

Filters combine, and apply again on every page, so a Connector Request decided while
you page through `status[]=pending` drops out of later pages, and one asked for again
while you page can appear twice or be skipped. A recent decision or block change,
made through this API or in claude.ai, may not show in reads right away.

**Accepted credentials:** an Admin API key with the `read:connectors` or `read:org_audit` scope, or a Compliance Access Key with the `read:compliance_org_data` scope. That scope is accepted only while the Compliance API is enabled.

Every request must include the beta header `anthropic-beta: ce-connectors-2026-09-16`. A request without it returns `404`, exactly as if the endpoint did not exist. The Connectors API is in beta and is available to Claude Enterprise organizations only. It is not available to Claude Platform (Claude Console) organizations, or to organizations with HIPAA readiness enabled.

## Query parameters

- `"actor_ids[]": optional array of string`

  Only the Connector Requests these members asked for (user IDs, prefixed `user_`); at most 100.

- `"directory_connector_ids[]": optional array of string`

  Only the Connector Requests for these directory connectors (prefixed `mcpd_`); at most 100.

- `limit: optional number`

  Page size; default 20, max 100.

  default: 20, minimum: 1, maximum: 100

- `organization_id: optional string`

  For a `read:compliance_org_data` or `read:org_audit` key created for all of a parent organization's linked organizations: a child organization of that parent to read instead of the organization the key was created in, given as the organization's UUID or its `org_`-prefixed ID. A value that is neither returns a 400; an organization that is not a child of the key's parent, or where the Connectors API is not available, returns a 404. Any other key may pass only its own organization's ID here; another organization returns a 404. A key with no organization of its own must always pass `organization_id`.

- `page: optional string`

  Opaque cursor from a previous response's `next_page`.

- `"status[]": optional array of BetaConnectorRequestStatus`

  Only Connector Requests with these statuses. Omit for all.

  - `"approved"`

  - `"denied"`

  - `"pending"`

## Headers

- `"anthropic-beta": array of AnthropicBeta`

  This endpoint is in beta: requests must send `ce-connectors-2026-09-16` in this header.

  - `string`

  - `"computer-use-2024-10-22"`

  - `"computer-use-2025-01-24"`

  - `"output-128k-2025-02-19"`

  - `"mcp-client-2025-04-04"`

  - `"mcp-client-2025-11-20"`

  - `"dev-full-thinking-2025-05-14"`

  - `"interleaved-thinking-2025-05-14"`

  - `"code-execution-2025-05-22"`

  - `"context-1m-2025-08-07"`

  - `"context-management-2025-06-27"`

  - `"model-context-window-exceeded-2025-08-26"`

  - `"fast-mode-2026-02-01"`

  - `"output-300k-2026-03-24"`

  - `"user-profiles-2026-03-24"`

  - `"user-profiles-2026-08-18"`

  - `"user-profiles-2026-09-04"`

  - `"advisor-tool-2026-03-01"`

  - `"managed-agents-2026-04-01"`

  - `"dreaming-2026-04-21"`

  - `"thinking-token-count-2026-05-13"`

  - `"server-side-fallback-2026-06-01"`

  - `"server-side-fallback-2026-07-01"`

  - `"fallback-credit-2026-06-01"`

  - `"fallback-credit-2026-07-01"`

  - `"agent-memory-2026-07-22"`

  - `"mid-conversation-tool-changes-2026-07-01"`

  - `"compact-2026-01-12"`

  - `"computer-use-2025-11-24"`

  - `"mcp-tunnels-2026-06-22"`

  - `"structured-outputs-2025-11-13"`

  - `"task-budgets-2026-03-13"`

  - `"thinking-display-updates-2026-08-18"`

  - `"mid-conversation-output-config-2026-07-01"`

  - `"thinking-binding-controls-2026-08-01"`

  - `"mid-conversation-system-clear-at-2026-08-21"`

  - `"compact-2026-09-04"`

  - `"inline-tools-2026-09-15"`

  - `"mcp-client-2026-09-15"`

  - `"ce-plugins-2026-09-01"`

  - `"spend-limit-reads-2026-09-26"`

  - `"telemetry-destinations-2026-08-11"`

  - `"webhooks-2026-10-07"`

  - `"admin-user-sign-out-2026-10-08"`

  - `"message-threads-2026-08-12"`

  - `"analytics-usage-cost-2026-08-24"`

  - `"experimental-claude-tag-2026-10-21"`

  - `"admin-ip-allowlist-2026-10-22"`

  - `"ce-claude-code-managed-settings-2026-10-06"`

  - `"ce-connectors-2026-09-16"`

  - `"ce-project-tags-2026-10-09"`

  - `"efs-2026-10-01"`

  - `"google-managed-data-controls-2026-09-01"`

  - `"mcp-client-2026-11-21"`

  - `"platform-efs-attestation-2026-11-05"`

  - `"resumption-2026-10-08"`

  - `"thinking-display-titles-2026-12-01"`

  - `"user-profiles-billing-2026-10-01"`

## Returns

- `data: array of BetaConnectorRequest`

  - `type: "connector_request"`

    Object type. Always `connector_request`.

    default: connector_request

  - `blocked: boolean`

    Whether a Connector Request Block is set on the connector, so that members cannot ask for it.

  - `connector_id: string or null`

    ID of the organization's Connector for this listing (prefixed `mcpsrv_`), however it was added. null while the organization has none, including after it removed one.

  - `created_at: string`

    RFC 3339 datetime string: when the earliest of its current requesters asked.

    format: date-time

  - `directory_connector: BetaDirectoryConnector`

    The directory connector the members asked for.

    - `type: "directory_connector"`

      Object type. Always `directory_connector`.

      default: directory_connector

    - `id: string`

      Tagged ID of the directory listing (`mcpd_` prefix). The same for every organization; distinct from the `mcpsrv_` ID an organization's enabled connector has.

    - `description: string or null`

      The listing's one-line description; null when the listing gives none, or once delisted.

    - `directory_url: string or null`

      The listing's page in the connector directory on claude.ai; null when the listing has no page yet, or once delisted.

    - `name: string or null`

      The listing's display name as members see it; when the directory no longer lists the connector, the name it last gave it, or null.

    - `url: string or null`

      The origin (scheme://host[:port]) of the server's URL, never its path or query; null when the listing has no fixed URL (none, or one chosen at enable time), or once delisted.

  - `latest_requested_at: string`

    RFC 3339 datetime string: when a member most recently asked.

    format: date-time

  - `resolution_id: string or null`

    Identifies the decision that `status` reports (prefixed `rsln_`); the same on every requester that decision answered. null while `pending`, or when that decision was made before decisions had identifiers.

  - `resolved_at: string or null`

    RFC 3339 datetime string: when the decision that `status` reports was made; null while `pending`.

    format: date-time

  - `resolved_by: BetaConnectorRequestResolvedBy or null`

    Who made the decision that `status` reports: an `api_actor` for an Admin API key, named even after the key is deleted, or a `user_actor` for an owner in claude.ai. null while `pending`, when the deciding owner has left the organization or deleted their account, or when Anthropic enabled the connector.

    - `BetaConnectorUserActor object`

      A member of the organization, by identity only: their user ID, name and
      email address.

      - `type: "user_actor"`

        Actor type. Always `user_actor`.

        default: user_actor

      - `email_address: string or null`

        The member's email address; null if the account was deleted.

      - `name: string or null`

        The member's full name; null if not set or the account was deleted.

      - `user_id: string`

        Tagged ID of the user (`user_` prefix).

    - `BetaConnectorAPIActor object`

      The Admin API key that acted, identified by its ID.

      - `type: "api_actor"`

        Actor type. Always `api_actor`.

        default: api_actor

      - `api_key_id: string`

        Tagged ID of the API key (`apikey_` prefix).

  - `status: BetaConnectorRequestStatus`

    `pending` while any member is waiting for a decision; otherwise the most recent decision, `approved` or `denied`, whether made through this API or in claude.ai. It reports the requests, not whether the connector is enabled now.

    - `"approved"`

    - `"denied"`

    - `"pending"`

- `next_page: string or null`

  Token to provide in as `page` in the subsequent request to retrieve the next page of data.

## Errors

Any method can also return the general [HTTP errors](https://platform.claude.com/docs/en/api/errors?sdk=http).

Each code below is the value of `error.details.error_code` in the response body.

- `too_many_connector_requests` (HTTP status 400)

  There are more connector requests than this endpoint can read in one call, and retrying will not help. The message says which filter, if any, narrows the call.

## Example

```bash
curl https://api.anthropic.com/v1/organizations/connector_requests \
    -H 'anthropic-version: 2026-10-21' \
    -H 'anthropic-beta: ce-connectors-2026-09-16' \
    -H "Authorization: Bearer $ANTHROPIC_API_KEY"
```

### Response (200)

```json
{
  "data": [
    {
      "blocked": true,
      "connector_id": "connector_id",
      "created_at": "2019-12-27T18:11:19.117Z",
      "directory_connector": {
        "id": "id",
        "description": "description",
        "directory_url": "directory_url",
        "name": "name",
        "type": "directory_connector",
        "url": "url"
      },
      "latest_requested_at": "2019-12-27T18:11:19.117Z",
      "resolution_id": "resolution_id",
      "resolved_at": "2019-12-27T18:11:19.117Z",
      "resolved_by": {
        "email_address": "email_address",
        "name": "name",
        "type": "user_actor",
        "user_id": "user_id"
      },
      "status": "approved",
      "type": "connector_request"
    }
  ],
  "next_page": "next_page"
}
```