---
title: List Connectors
url: https://platform.claude.com/docs/en/api/beta/organization/connectors/list
---

# List Connectors

**GET** `/v1/organizations/connectors`

List the organization's Connectors, the most recently added first.

A Connector is a remote MCP server the organization has added for its members: from
the connector directory in claude.ai, as a custom connector by URL, by approving a
Connector Request, or added by Anthropic (see `created_by`). A removed connector is not
listed. `enabled` is the owner's on/off switch, and `tool_policies` are the most the
owner lets members allow for each tool, with `*` as the connector-wide default. What
each RBAC Role grants for a connector is on the List Connector RBAC Roles endpoint.

**Accepted credentials:** an Admin API key with the `read:connectors` or `read:org_audit` scope, or a Compliance Access Key with the `read:compliance_org_data` scope. That scope is accepted only while the Compliance API is enabled.

Every request must include the beta header `anthropic-beta: ce-connectors-2026-09-16`. A request without it returns `404`, exactly as if the endpoint did not exist. The Connectors API is in beta and is available to Claude Enterprise organizations only. It is not available to Claude Platform (Claude Console) organizations, or to organizations with HIPAA readiness enabled.

## Query parameters

- `"created_at[gt]": optional string`

  RFC 3339 timestamp bound; combine [gte], [gt], [lte], [lt].

  format: date-time

- `"created_at[gte]": optional string`

  RFC 3339 timestamp bound; combine [gte], [gt], [lte], [lt].

  format: date-time

- `"created_at[lt]": optional string`

  RFC 3339 timestamp bound; combine [gte], [gt], [lte], [lt].

  format: date-time

- `"created_at[lte]": optional string`

  RFC 3339 timestamp bound; combine [gte], [gt], [lte], [lt].

  format: date-time

- `"directory_connector_ids[]": optional array of string`

  Only connectors added from these directory listings (prefixed `mcpd_`); at most 100.

- `enabled: optional boolean`

  Only connectors whose `enabled` switch has this value.

- `installation_source: optional "custom" or "directory"`

  Only connectors added this way: `directory` or `custom`.

  - `"custom"`

  - `"directory"`

- `limit: optional number`

  Page size; default 20, max 100.

  default: 20, minimum: 1, maximum: 100

- `organization_id: optional string`

  For a `read:compliance_org_data` or `read:org_audit` key created for all of a parent organization's linked organizations: a child organization of that parent to read instead of the organization the key was created in, given as the organization's UUID or its `org_`-prefixed ID. A value that is neither returns a 400; an organization that is not a child of the key's parent, or where the Connectors API is not available, returns a 404. Any other key may pass only its own organization's ID here; another organization returns a 404. A key with no organization of its own must always pass `organization_id`.

- `page: optional string`

  Opaque cursor from a previous response's `next_page`.

## Headers

- `"anthropic-beta": array of AnthropicBeta`

  This endpoint is in beta: requests must send `ce-connectors-2026-09-16` in this header.

  - `string`

  - `"computer-use-2024-10-22"`

  - `"computer-use-2025-01-24"`

  - `"output-128k-2025-02-19"`

  - `"mcp-client-2025-04-04"`

  - `"mcp-client-2025-11-20"`

  - `"dev-full-thinking-2025-05-14"`

  - `"interleaved-thinking-2025-05-14"`

  - `"code-execution-2025-05-22"`

  - `"context-1m-2025-08-07"`

  - `"context-management-2025-06-27"`

  - `"model-context-window-exceeded-2025-08-26"`

  - `"fast-mode-2026-02-01"`

  - `"output-300k-2026-03-24"`

  - `"user-profiles-2026-03-24"`

  - `"user-profiles-2026-08-18"`

  - `"user-profiles-2026-09-04"`

  - `"advisor-tool-2026-03-01"`

  - `"managed-agents-2026-04-01"`

  - `"dreaming-2026-04-21"`

  - `"thinking-token-count-2026-05-13"`

  - `"server-side-fallback-2026-06-01"`

  - `"server-side-fallback-2026-07-01"`

  - `"fallback-credit-2026-06-01"`

  - `"fallback-credit-2026-07-01"`

  - `"agent-memory-2026-07-22"`

  - `"mid-conversation-tool-changes-2026-07-01"`

  - `"compact-2026-01-12"`

  - `"computer-use-2025-11-24"`

  - `"mcp-tunnels-2026-06-22"`

  - `"structured-outputs-2025-11-13"`

  - `"task-budgets-2026-03-13"`

  - `"thinking-display-updates-2026-08-18"`

  - `"mid-conversation-output-config-2026-07-01"`

  - `"thinking-binding-controls-2026-08-01"`

  - `"mid-conversation-system-clear-at-2026-08-21"`

  - `"compact-2026-09-04"`

  - `"inline-tools-2026-09-15"`

  - `"mcp-client-2026-09-15"`

  - `"ce-plugins-2026-09-01"`

  - `"spend-limit-reads-2026-09-26"`

  - `"telemetry-destinations-2026-08-11"`

  - `"webhooks-2026-10-07"`

  - `"admin-user-sign-out-2026-10-08"`

  - `"message-threads-2026-08-12"`

  - `"analytics-usage-cost-2026-08-24"`

  - `"experimental-claude-tag-2026-10-21"`

  - `"admin-ip-allowlist-2026-10-22"`

  - `"ce-claude-code-managed-settings-2026-10-06"`

  - `"ce-connectors-2026-09-16"`

  - `"ce-project-tags-2026-10-09"`

  - `"efs-2026-10-01"`

  - `"google-managed-data-controls-2026-09-01"`

  - `"mcp-client-2026-11-21"`

  - `"platform-efs-attestation-2026-11-05"`

  - `"resumption-2026-10-08"`

  - `"thinking-display-titles-2026-12-01"`

  - `"user-profiles-billing-2026-10-01"`

## Returns

- `data: array of BetaConnector`

  - `type: "connector"`

    Object type. Always `connector`.

    default: connector

  - `id: string`

    Tagged ID of the connector (`mcpsrv_` prefix).

  - `created_at: string`

    RFC 3339 datetime string: when the organization added the connector.

    format: date-time

  - `created_by: BetaConnectorUserActor or BetaConnectorAPIActor or BetaConnectorSystemActor or null`

    Who added the connector: a `user_actor` for a member, an `api_actor` for an Admin API key, or a `system_actor` for an automated Anthropic process (see its `service`). null when this is not known: a connector at the URL of one of the default connectors Anthropic adds to organizations, added before 2026-07-01 UTC, when either Anthropic or a member may have added it; or, rarely, one added by an account that no longer exists. A `user_actor`'s `name` and `email_address` are null once the person has left the organization or deleted their account.

    - `BetaConnectorUserActor object`

      A member of the organization, by identity only: their user ID, name and
      email address.

      - `type: "user_actor"`

        Actor type. Always `user_actor`.

        default: user_actor

      - `email_address: string or null`

        The member's email address; null if the account was deleted.

      - `name: string or null`

        The member's full name; null if not set or the account was deleted.

      - `user_id: string`

        Tagged ID of the user (`user_` prefix).

    - `BetaConnectorAPIActor object`

      The Admin API key that acted, identified by its ID.

      - `type: "api_actor"`

        Actor type. Always `api_actor`.

        default: api_actor

      - `api_key_id: string`

        Tagged ID of the API key (`apikey_` prefix).

    - `BetaConnectorSystemActor object`

      An automated Anthropic process, acting without a member or an API key.

      - `type: "system_actor"`

        Actor type. Always `system_actor`.

        default: system_actor

      - `service: string or null`

        Which Anthropic process acted: `default-connectors`, which adds an organization's default connectors, or `connector-migration`, which turned the organization's earlier Google integrations (Gmail, Google Calendar, Google Drive) into connectors. Always set on a Connector.

  - `directory_connector: BetaDirectoryConnector or null`

    The directory listing the connector was added from; null for a custom connector.

    - `type: "directory_connector"`

      Object type. Always `directory_connector`.

      default: directory_connector

    - `id: string`

      Tagged ID of the directory listing (`mcpd_` prefix). The same for every organization; distinct from the `mcpsrv_` ID an organization's enabled connector has.

    - `description: string or null`

      The listing's one-line description; null when the listing gives none, or once delisted.

    - `directory_url: string or null`

      The listing's page in the connector directory on claude.ai; null when the listing has no page yet, or once delisted.

    - `name: string or null`

      The listing's display name as members see it; when the directory no longer lists the connector, the name it last gave it, or null.

    - `url: string or null`

      The origin (scheme://host[:port]) of the server's URL, never its path or query; null when the listing has no fixed URL (none, or one chosen at enable time), or once delisted.

  - `enabled: boolean`

    The owner's on/off switch: false exactly when `tool_policies` has a `*` entry of `blocked`.

  - `installation_source: "custom" or "directory"`

    `directory` when added from a directory listing, otherwise `custom`.

    - `"custom"`

    - `"directory"`

  - `managed_auth: boolean`

    Whether managed sign-in through the organization's identity provider is on.

  - `name: string or null`

    Display name; null when it cannot currently be read.

  - `tool_policies: array of BetaConnectorToolPolicy`

    The most the owner lets members allow for each tool. A tool without an entry is unrestricted; `*` comes first, then entries by `tool_name`, each name once.

    - `max_permission: "allow" or "ask" or "blocked"`

      The most a member may choose for the tool: `allow` (Claude calls it without asking), `ask` (the member approves each call) or `blocked` (the tool cannot be used).

      - `"allow"`

      - `"ask"`

      - `"blocked"`

    - `tool_name: string`

      The tool's name, or `*` for the connector-wide default.

  - `updated_at: string`

    RFC 3339 datetime string: when the connector's name, URL or other settings last changed. Setting a tool restriction alone does not change it.

    format: date-time

  - `updated_by: BetaConnectorUserActor or BetaConnectorAPIActor or null`

    Who last changed the connector's own settings; null until someone has, or when the last change was Anthropic's. A `user_actor`'s `name` and `email_address` follow the same rule as on `created_by`.

    - `BetaConnectorUserActor object`

      A member of the organization, by identity only: their user ID, name and
      email address.

    - `BetaConnectorAPIActor object`

      The Admin API key that acted, identified by its ID.

  - `url: string or null`

    The origin (scheme://host[:port]) of the connector's URL, never its path or query; null when the stored URL has no publishable origin.

- `next_page: string or null`

  Token to provide in as `page` in the subsequent request to retrieve the next page of data.

## Errors

Any method can also return the general [HTTP errors](https://platform.claude.com/docs/en/api/errors?sdk=http).

Each code below is the value of `error.details.error_code` in the response body.

- `too_many_connectors` (HTTP status 400)

  The organization has more connectors than this endpoint can list or, with the `enabled` filter, more connector tool restrictions than it can filter by, and retrying will not help. The message says whether listing without `enabled` will.

## Example

```bash
curl https://api.anthropic.com/v1/organizations/connectors \
    -H 'anthropic-version: 2026-10-21' \
    -H 'anthropic-beta: ce-connectors-2026-09-16' \
    -H "Authorization: Bearer $ANTHROPIC_API_KEY"
```

### Response (200)

```json
{
  "data": [
    {
      "id": "id",
      "created_at": "2019-12-27T18:11:19.117Z",
      "created_by": {
        "email_address": "email_address",
        "name": "name",
        "type": "user_actor",
        "user_id": "user_id"
      },
      "directory_connector": {
        "id": "id",
        "description": "description",
        "directory_url": "directory_url",
        "name": "name",
        "type": "directory_connector",
        "url": "url"
      },
      "enabled": true,
      "installation_source": "custom",
      "managed_auth": true,
      "name": "name",
      "tool_policies": [
        {
          "max_permission": "allow",
          "tool_name": "tool_name"
        }
      ],
      "type": "connector",
      "updated_at": "2019-12-27T18:11:19.117Z",
      "updated_by": {
        "email_address": "email_address",
        "name": "name",
        "type": "user_actor",
        "user_id": "user_id"
      },
      "url": "url"
    }
  ],
  "next_page": "next_page"
}
```