---
title: List Credentials
url: https://platform.claude.com/docs/en/api/beta/vaults/credentials/list
---

# List Credentials

**GET** `/v1/vaults/{vault_id}/credentials`

List Credentials

## Path parameters

- `vault_id: string`

  Identifier of the vault to list credentials for.

## Query parameters

- `include_archived: optional boolean`

  Whether to include archived credentials in the results. Defaults to `false`.

- `limit: optional number`

  Maximum number of credentials to return per page. Defaults to 20, maximum 100.

  format: int32, maximum: 100

- `page: optional string`

  The `next_page` value from a previous [List Credentials](https://platform.claude.com/docs/en/api/beta/vaults/credentials/list?sdk=http) response, to get the next page. Leave it out to get the first page.

## Headers

- `"anthropic-version": optional string`

  The version of the Claude API you want to use.

  Read more about versioning and our version history [here](https://platform.claude.com/docs/en/api/versioning?sdk=http).

- `"anthropic-beta": optional array of AnthropicBeta`

  This endpoint is in beta: requests must send `managed-agents-2026-04-01` in this header.

  - `string`

  - `"computer-use-2024-10-22"`

  - `"computer-use-2025-01-24"`

  - `"output-128k-2025-02-19"`

  - `"mcp-client-2025-04-04"`

  - `"mcp-client-2025-11-20"`

  - `"dev-full-thinking-2025-05-14"`

  - `"interleaved-thinking-2025-05-14"`

  - `"code-execution-2025-05-22"`

  - `"context-1m-2025-08-07"`

  - `"context-management-2025-06-27"`

  - `"model-context-window-exceeded-2025-08-26"`

  - `"fast-mode-2026-02-01"`

  - `"output-300k-2026-03-24"`

  - `"user-profiles-2026-03-24"`

  - `"user-profiles-2026-08-18"`

  - `"user-profiles-2026-09-04"`

  - `"advisor-tool-2026-03-01"`

  - `"managed-agents-2026-04-01"`

  - `"dreaming-2026-04-21"`

  - `"thinking-token-count-2026-05-13"`

  - `"server-side-fallback-2026-06-01"`

  - `"server-side-fallback-2026-07-01"`

  - `"fallback-credit-2026-06-01"`

  - `"fallback-credit-2026-07-01"`

  - `"agent-memory-2026-07-22"`

  - `"mid-conversation-tool-changes-2026-07-01"`

  - `"compact-2026-01-12"`

  - `"computer-use-2025-11-24"`

  - `"mcp-tunnels-2026-06-22"`

  - `"structured-outputs-2025-11-13"`

  - `"task-budgets-2026-03-13"`

  - `"thinking-display-updates-2026-08-18"`

  - `"mid-conversation-output-config-2026-07-01"`

  - `"thinking-binding-controls-2026-08-01"`

  - `"mid-conversation-system-clear-at-2026-08-21"`

  - `"compact-2026-09-04"`

  - `"inline-tools-2026-09-15"`

  - `"mcp-client-2026-09-15"`

  - `"ce-plugins-2026-09-01"`

  - `"spend-limit-reads-2026-09-26"`

  - `"telemetry-destinations-2026-08-11"`

  - `"webhooks-2026-10-07"`

  - `"admin-user-sign-out-2026-10-08"`

  - `"message-threads-2026-08-12"`

  - `"analytics-usage-cost-2026-08-24"`

  - `"experimental-claude-tag-2026-10-21"`

  - `"admin-ip-allowlist-2026-10-22"`

  - `"ce-claude-code-managed-settings-2026-10-06"`

  - `"ce-connectors-2026-09-16"`

  - `"ce-project-tags-2026-10-09"`

  - `"efs-2026-10-01"`

  - `"google-managed-data-controls-2026-09-01"`

  - `"mcp-client-2026-11-21"`

  - `"platform-efs-attestation-2026-11-05"`

  - `"resumption-2026-10-08"`

  - `"thinking-display-titles-2026-12-01"`

  - `"user-profiles-billing-2026-10-01"`

- `"anthropic-workspace-id": optional string`

  Optional header to select the Workspace for this request. The value is a Workspace ID (for example, `wrkspc_011CZkZaBF1tNoB5wlCeusgy`).

  Only needed for credentials that can act on more than one Workspace. A credential that belongs to a specific Workspace may omit it; if sent, it must match that Workspace.

## Returns

- `data: optional array of BetaManagedAgentsCredential`

  The credentials on this page, newest first.

  - `type: "vault_credential"`

  - `id: string`

    The unique ID of the credential (`vcrd_...`).

  - `archived_at: string or null`

    When the credential was archived. Null if not archived.

    format: date-time

  - `auth: BetaManagedAgentsMCPOAuthAuthResponse or BetaManagedAgentsStaticBearerAuthResponse or BetaManagedAgentsEnvironmentVariableAuthResponse`

    Authentication configuration for this credential.

    - `BetaManagedAgentsMCPOAuthAuthResponse object`

      OAuth credential details for an MCP server.

      - `type: "mcp_oauth"`

      - `mcp_server_url: string`

        URL of the MCP server this credential authenticates against.

      - `expires_at: optional string or null`

        When the credential's access token expires, in RFC 3339. Absent if the expiry isn't known.

        format: date-time

      - `refresh: optional BetaManagedAgentsMCPOAuthRefreshResponse or null`

        Refresh token configuration, if the credential supports token refresh.

        - `client_id: string`

          The OAuth client ID used when refreshing the access token.

        - `token_endpoint: string`

          Token endpoint URL used to refresh the access token.

        - `token_endpoint_auth: BetaManagedAgentsTokenEndpointAuthNoneResponse or BetaManagedAgentsTokenEndpointAuthBasicResponse or BetaManagedAgentsTokenEndpointAuthPostResponse`

          - `BetaManagedAgentsTokenEndpointAuthNoneResponse object`

            Token endpoint requires no client authentication.

            - `type: "none"`

          - `BetaManagedAgentsTokenEndpointAuthBasicResponse object`

            Token endpoint uses HTTP Basic authentication with client credentials.

            - `type: "client_secret_basic"`

          - `BetaManagedAgentsTokenEndpointAuthPostResponse object`

            Token endpoint uses POST body authentication with client credentials.

            - `type: "client_secret_post"`

        - `resource: optional string or null`

          OAuth resource indicator.

        - `scope: optional string or null`

          OAuth scope for the refresh request.

    - `BetaManagedAgentsStaticBearerAuthResponse object`

      Static bearer token credential details for an MCP server.

      - `type: "static_bearer"`

      - `mcp_server_url: string`

        URL of the MCP server this credential authenticates against.

    - `BetaManagedAgentsEnvironmentVariableAuthResponse object`

      Environment variable credential details. The secret value is never returned.

      - `type: "environment_variable"`

      - `injection_location: BetaManagedAgentsInjectionLocationResponse`

        Where in the outbound request the secret value is substituted.

        - `body: boolean`

          Whether the placeholder is substituted in the request body.

        - `header: boolean`

          Whether the placeholder is substituted in request header values.

      - `networking: BetaManagedAgentsUnrestrictedCredentialNetworkingResponse or BetaManagedAgentsLimitedCredentialNetworkingResponse`

        Outbound hosts the secret value is substituted on.

        - `BetaManagedAgentsUnrestrictedCredentialNetworkingResponse object`

          The secret is substituted on any host the session's Environment network policy permits egress to.

          - `type: "unrestricted"`

        - `BetaManagedAgentsLimitedCredentialNetworkingResponse object`

          The secret is substituted only on requests to the listed hosts.

          - `type: "limited"`

          - `allowed_hosts: array of string`

            The destination hosts of the outbound requests that the credential's secret is substituted into.

            An entry matches the request host exactly. An entry such as `*.example.com` matches any subdomain of `example.com` but not `example.com` itself.

      - `secret_name: string`

        Name of the environment variable.

  - `created_at: string`

    A timestamp in RFC 3339 format

    format: date-time

  - `metadata: map[string]`

    Arbitrary key-value metadata attached to the credential.

  - `updated_at: string`

    A timestamp in RFC 3339 format

    format: date-time

  - `vault_id: string`

    Identifier of the vault this credential belongs to.

  - `display_name: optional string or null`

    Human-readable name for the credential.

- `next_page: optional string or null`

  Pagination token for the next page, or null if no more results.

## Example

```bash
curl https://api.anthropic.com/v1/vaults/$VAULT_ID/credentials \
    -H 'anthropic-version: 2026-10-21' \
    -H 'anthropic-beta: managed-agents-2026-04-01' \
    -H "Authorization: Bearer $ANTHROPIC_API_KEY"
```

### Response (200)

```json
{
  "data": [
    {
      "id": "vcrd_011CZkZEMt8gZan2iYPQfSkw",
      "archived_at": null,
      "auth": {
        "mcp_server_url": "https://example-server.modelcontextprotocol.io/sse",
        "type": "static_bearer"
      },
      "created_at": "2026-03-15T10:00:00Z",
      "metadata": {
        "environment": "production"
      },
      "type": "vault_credential",
      "updated_at": "2026-03-15T10:00:00Z",
      "vault_id": "vlt_011CZkZDLs7fYzm1hXNPeRjv",
      "display_name": "Example credential"
    }
  ],
  "next_page": "page_MjAyNS0wNS0xNFQwMDowMDowMFo="
}
```

## Example (Claude Platform on AWS)

```bash
curl https://aws-external-anthropic.$AWS_REGION.api.aws/v1/vaults/$VAULT_ID/credentials \
    -H 'anthropic-version: 2026-10-21' \
    -H 'anthropic-beta: managed-agents-2026-04-01' \
    --aws-sigv4 "aws:amz:$AWS_REGION:aws-external-anthropic" \
    --user "$AWS_ACCESS_KEY_ID:$AWS_SECRET_ACCESS_KEY" \
    -H "x-amz-security-token: $AWS_SESSION_TOKEN" \
    -H "anthropic-workspace-id: $ANTHROPIC_AWS_WORKSPACE_ID"
```

## Example (Google Cloud, Anthropic managed)

```bash
curl https://claude.googleapis.com/v1/projects/$ANTHROPIC_GOOGLE_CLOUD_PROJECT/locations/global/workspaces/$ANTHROPIC_GOOGLE_CLOUD_WORKSPACE_ID/invoke/v1/vaults/$VAULT_ID/credentials \
    -H 'anthropic-version: 2026-10-21' \
    -H 'anthropic-beta: managed-agents-2026-04-01' \
    -H "Authorization: Bearer $(gcloud auth application-default print-access-token)"
```