---
title: List Deployment Runs
url: https://platform.claude.com/docs/en/api/beta/deployment_runs/list
---

# List Deployment Runs

**GET** `/v1/deployment_runs`

List Deployment Runs

## Query parameters

- `"created_at[gt]": optional string`

  Return runs created strictly after this time (exclusive).

  format: date-time

- `"created_at[gte]": optional string`

  Return runs created at or after this time (inclusive).

  format: date-time

- `"created_at[lt]": optional string`

  Return runs created strictly before this time (exclusive).

  format: date-time

- `"created_at[lte]": optional string`

  Return runs created at or before this time (inclusive).

  format: date-time

- `deployment_id: optional string`

  Filter to a specific deployment. Omit to list across all deployments in the workspace. Filtering by a non-existent `deployment_id` returns 200 with empty data.

- `has_error: optional boolean`

  Filter: true for runs with non-null `error`, false for runs with non-null `session_id`. Omit for all.

- `limit: optional number`

  Maximum results per page. Default 20, maximum 1000.

  format: int32, maximum: 1000

- `page: optional string`

  Opaque pagination cursor. Pass `next_page` from the previous response. Invalid or expired cursors return 400.

- `trigger_type: optional BetaManagedAgentsTriggerType`

  Filter runs by what triggered them. Omit to return all runs.

  - `"schedule"`

    The run was fired by the deployment's cron schedule.

  - `"manual"`

    The run was started manually by creating a session directly against the deployment.

## Headers

- `"anthropic-version": optional string`

  The version of the Claude API you want to use.

  Read more about versioning and our version history [here](https://platform.claude.com/docs/en/api/versioning?sdk=http).

- `"anthropic-beta": optional array of AnthropicBeta`

  This endpoint is in beta: requests must send `managed-agents-2026-04-01` in this header.

  - `string`

  - `"computer-use-2024-10-22"`

  - `"computer-use-2025-01-24"`

  - `"output-128k-2025-02-19"`

  - `"mcp-client-2025-04-04"`

  - `"mcp-client-2025-11-20"`

  - `"dev-full-thinking-2025-05-14"`

  - `"interleaved-thinking-2025-05-14"`

  - `"code-execution-2025-05-22"`

  - `"context-1m-2025-08-07"`

  - `"context-management-2025-06-27"`

  - `"model-context-window-exceeded-2025-08-26"`

  - `"fast-mode-2026-02-01"`

  - `"output-300k-2026-03-24"`

  - `"user-profiles-2026-03-24"`

  - `"user-profiles-2026-08-18"`

  - `"user-profiles-2026-09-04"`

  - `"advisor-tool-2026-03-01"`

  - `"managed-agents-2026-04-01"`

  - `"dreaming-2026-04-21"`

  - `"thinking-token-count-2026-05-13"`

  - `"server-side-fallback-2026-06-01"`

  - `"server-side-fallback-2026-07-01"`

  - `"fallback-credit-2026-06-01"`

  - `"fallback-credit-2026-07-01"`

  - `"agent-memory-2026-07-22"`

  - `"mid-conversation-tool-changes-2026-07-01"`

  - `"compact-2026-01-12"`

  - `"computer-use-2025-11-24"`

  - `"mcp-tunnels-2026-06-22"`

  - `"structured-outputs-2025-11-13"`

  - `"task-budgets-2026-03-13"`

  - `"thinking-display-updates-2026-08-18"`

  - `"mid-conversation-output-config-2026-07-01"`

  - `"thinking-binding-controls-2026-08-01"`

  - `"mid-conversation-system-clear-at-2026-08-21"`

  - `"compact-2026-09-04"`

  - `"inline-tools-2026-09-15"`

  - `"mcp-client-2026-09-15"`

  - `"ce-plugins-2026-09-01"`

  - `"spend-limit-reads-2026-09-26"`

  - `"telemetry-destinations-2026-08-11"`

  - `"webhooks-2026-10-07"`

  - `"admin-user-sign-out-2026-10-08"`

  - `"message-threads-2026-08-12"`

  - `"analytics-usage-cost-2026-08-24"`

  - `"experimental-claude-tag-2026-10-21"`

  - `"admin-ip-allowlist-2026-10-22"`

  - `"ce-claude-code-managed-settings-2026-10-06"`

  - `"ce-connectors-2026-09-16"`

  - `"ce-project-tags-2026-10-09"`

  - `"efs-2026-10-01"`

  - `"google-managed-data-controls-2026-09-01"`

  - `"mcp-client-2026-11-21"`

  - `"platform-efs-attestation-2026-11-05"`

  - `"resumption-2026-10-08"`

  - `"thinking-display-titles-2026-12-01"`

  - `"user-profiles-billing-2026-10-01"`

- `"anthropic-workspace-id": optional string`

  Optional header to select the Workspace for this request. The value is a Workspace ID (for example, `wrkspc_011CZkZaBF1tNoB5wlCeusgy`).

  Only needed for credentials that can act on more than one Workspace. A credential that belongs to a specific Workspace may omit it; if sent, it must match that Workspace.

## Returns

- `data: array of BetaManagedAgentsDeploymentRun`

  List of deployment runs.

  - `type: "deployment_run"`

  - `id: string`

    Unique identifier for this run (`drun_...`).

  - `agent: BetaManagedAgentsAgentReference`

    Snapshot of the agent at fire time. Always fully resolved — deployments pin agent + version.

    - `type: "agent"`

    - `id: string`

    - `version: number`

      format: int32

  - `created_at: string`

    Time this run record was persisted.

    format: date-time

  - `deployment_id: string`

    ID of the deployment that produced this run.

  - `error: BetaManagedAgentsEnvironmentArchivedRunErrorObject or BetaManagedAgentsAgentArchivedRunErrorObject or BetaManagedAgentsEnvironmentNotFoundRunErrorObject or 13 more or null`

    Populated on creation failure. Null on success. Exactly one of `session_id` or `error` is non-null.

    - `BetaManagedAgentsEnvironmentArchivedRunErrorObject object`

      The deployment's environment was archived.

      - `type: "environment_archived_error"`

      - `message: string`

        Human-readable error description.

    - `BetaManagedAgentsAgentArchivedRunErrorObject object`

      The deployment's agent was archived.

      - `type: "agent_archived_error"`

      - `message: string`

        Human-readable error description.

    - `BetaManagedAgentsEnvironmentNotFoundRunErrorObject object`

      The deployment's environment no longer exists.

      - `type: "environment_not_found_error"`

      - `message: string`

        Human-readable error description.

    - `BetaManagedAgentsVaultNotFoundRunErrorObject object`

      A vault referenced by the deployment no longer exists.

      - `type: "vault_not_found_error"`

      - `message: string`

        Human-readable error description.

    - `BetaManagedAgentsVaultArchivedRunErrorObject object`

      A vault referenced by the deployment is archived.

      - `type: "vault_archived_error"`

      - `message: string`

        Human-readable error description.

    - `BetaManagedAgentsFileNotFoundRunErrorObject object`

      A file resource referenced by the deployment no longer exists.

      - `type: "file_not_found_error"`

      - `message: string`

        Human-readable error description.

    - `BetaManagedAgentsMemoryStoreArchivedRunErrorObject object`

      A memory store referenced by the deployment is archived.

      - `type: "memory_store_archived_error"`

      - `message: string`

        Human-readable error description.

    - `BetaManagedAgentsSkillNotFoundRunErrorObject object`

      A skill referenced by the deployment's agent no longer exists.

      - `type: "skill_not_found_error"`

      - `message: string`

        Human-readable error description.

    - `BetaManagedAgentsSessionResourceNotFoundRunErrorObject object`

      A referenced resource no longer exists and its kind was not reported.

      - `type: "session_resource_not_found_error"`

      - `message: string`

        Human-readable error description.

    - `BetaManagedAgentsWorkspaceArchivedRunErrorObject object`

      The deployment's workspace was archived.

      - `type: "workspace_archived_error"`

      - `message: string`

        Human-readable error description.

    - `BetaManagedAgentsOrganizationDisabledRunErrorObject object`

      The deployment's organization is disabled.

      - `type: "organization_disabled_error"`

      - `message: string`

        Human-readable error description.

    - `BetaManagedAgentsSessionRateLimitedRunErrorObject object`

      Session creation was rejected due to rate limiting. The schedule keeps firing; subsequent runs may succeed.

      - `type: "session_rate_limited_error"`

      - `message: string`

        Human-readable error description.

    - `BetaManagedAgentsSessionCreationRejectedRunErrorObject object`

      The session create request was rejected with a non-retryable validation error.

      - `type: "session_creation_rejected_error"`

      - `message: string`

        Human-readable error description.

    - `BetaManagedAgentsUnknownRunErrorObject object`

      An unknown or unexpected error caused the run to fail. A fallback variant; clients that do not recognize a new error type can match on message alone.

      - `type: "unknown_error"`

      - `message: string`

        Human-readable error description.

    - `BetaManagedAgentsSelfHostedResourcesUnsupportedRunErrorObject object`

      The deployment configures resources, but its environment is self-hosted and cannot mount them.

      - `type: "self_hosted_resources_unsupported_error"`

      - `message: string`

        Human-readable error description.

    - `BetaManagedAgentsMCPEgressBlockedRunErrorObject object`

      An MCP server host used by the deployment's agent is blocked by the environment's network policy.

      - `type: "mcp_egress_blocked_error"`

      - `message: string`

        Human-readable error description.

  - `session_id: string or null`

    Populated on success. Null on creation failure. Exactly one of `session_id` or `error` is non-null.

  - `trigger_context: BetaManagedAgentsTriggerContext`

    What triggered this run and trigger-specific metadata.

    - `BetaManagedAgentsScheduleTriggerContext object`

      The run was fired by the deployment's cron schedule.

      - `type: "schedule"`

      - `scheduled_at: string`

        The UTC instant at which the cron expression matched in the configured timezone, before jitter is applied. At most one run is recorded per (`deployment_id`, `scheduled_at`) pair.

        format: date-time

    - `BetaManagedAgentsManualTriggerContext object`

      The run was started manually by creating a session directly against the deployment.

      - `type: "manual"`

- `next_page: optional string or null`

  Opaque cursor for the next page. Null when no more results.

## Example

```bash
curl https://api.anthropic.com/v1/deployment_runs \
    -H 'anthropic-version: 2026-10-21' \
    -H 'anthropic-beta: managed-agents-2026-04-01' \
    -H "Authorization: Bearer $ANTHROPIC_API_KEY"
```

### Response (200)

```json
{
  "data": [
    {
      "id": "id",
      "agent": {
        "id": "agent_011CZkYqphY8vELVzwCUpqiQ",
        "type": "agent",
        "version": 1
      },
      "created_at": "2019-12-27T18:11:19.117Z",
      "deployment_id": "deployment_id",
      "error": {
        "message": "message",
        "type": "environment_archived_error"
      },
      "session_id": "session_id",
      "trigger_context": {
        "scheduled_at": "2019-12-27T18:11:19.117Z",
        "type": "schedule"
      },
      "type": "deployment_run"
    }
  ],
  "next_page": "next_page"
}
```

## Example (Claude Platform on AWS)

```bash
curl https://aws-external-anthropic.$AWS_REGION.api.aws/v1/deployment_runs \
    -H 'anthropic-version: 2026-10-21' \
    -H 'anthropic-beta: managed-agents-2026-04-01' \
    --aws-sigv4 "aws:amz:$AWS_REGION:aws-external-anthropic" \
    --user "$AWS_ACCESS_KEY_ID:$AWS_SECRET_ACCESS_KEY" \
    -H "x-amz-security-token: $AWS_SESSION_TOKEN" \
    -H "anthropic-workspace-id: $ANTHROPIC_AWS_WORKSPACE_ID"
```

## Example (Google Cloud, Anthropic managed)

```bash
curl https://claude.googleapis.com/v1/projects/$ANTHROPIC_GOOGLE_CLOUD_PROJECT/locations/global/workspaces/$ANTHROPIC_GOOGLE_CLOUD_WORKSPACE_ID/invoke/v1/deployment_runs \
    -H 'anthropic-version: 2026-10-21' \
    -H 'anthropic-beta: managed-agents-2026-04-01' \
    -H "Authorization: Bearer $(gcloud auth application-default print-access-token)"
```