---
title: List Deployments
url: https://platform.claude.com/docs/en/api/beta/deployments/list
---

# List Deployments

**GET** `/v1/deployments`

List Deployments

## Query parameters

- `agent_id: optional string`

  Filter by agent ID.

- `"created_at[gte]": optional string`

  Return deployments created at or after this time (inclusive).

  format: date-time

- `"created_at[lte]": optional string`

  Return deployments created at or before this time (inclusive).

  format: date-time

- `include_archived: optional boolean`

  When true, includes archived deployments. Default: false (exclude archived).

- `limit: optional number`

  Maximum results per page. Default 20, maximum 100.

  format: int32, maximum: 100

- `page: optional string`

  Opaque pagination cursor.

- `status: optional BetaManagedAgentsDeploymentStatus`

  Filter by status: `active` or `paused`. Omit for both. To include archived deployments, use `include_archived` instead; the two cannot be combined.

  - `"active"`

    The deployment is active and can run sessions. Archived deployments also report this status; check `archived_at` to distinguish them.

  - `"paused"`

    The deployment is paused. Autonomous triggers are suppressed; manual runs are still permitted.

## Headers

- `"anthropic-version": optional string`

  The version of the Claude API you want to use.

  Read more about versioning and our version history [here](https://platform.claude.com/docs/en/api/versioning?sdk=http).

- `"anthropic-beta": optional array of AnthropicBeta`

  This endpoint is in beta: requests must send `managed-agents-2026-04-01` in this header.

  - `string`

  - `"computer-use-2024-10-22"`

  - `"computer-use-2025-01-24"`

  - `"output-128k-2025-02-19"`

  - `"mcp-client-2025-04-04"`

  - `"mcp-client-2025-11-20"`

  - `"dev-full-thinking-2025-05-14"`

  - `"interleaved-thinking-2025-05-14"`

  - `"code-execution-2025-05-22"`

  - `"context-1m-2025-08-07"`

  - `"context-management-2025-06-27"`

  - `"model-context-window-exceeded-2025-08-26"`

  - `"fast-mode-2026-02-01"`

  - `"output-300k-2026-03-24"`

  - `"user-profiles-2026-03-24"`

  - `"user-profiles-2026-08-18"`

  - `"user-profiles-2026-09-04"`

  - `"advisor-tool-2026-03-01"`

  - `"managed-agents-2026-04-01"`

  - `"dreaming-2026-04-21"`

  - `"thinking-token-count-2026-05-13"`

  - `"server-side-fallback-2026-06-01"`

  - `"server-side-fallback-2026-07-01"`

  - `"fallback-credit-2026-06-01"`

  - `"fallback-credit-2026-07-01"`

  - `"agent-memory-2026-07-22"`

  - `"mid-conversation-tool-changes-2026-07-01"`

  - `"compact-2026-01-12"`

  - `"computer-use-2025-11-24"`

  - `"mcp-tunnels-2026-06-22"`

  - `"structured-outputs-2025-11-13"`

  - `"task-budgets-2026-03-13"`

  - `"thinking-display-updates-2026-08-18"`

  - `"mid-conversation-output-config-2026-07-01"`

  - `"thinking-binding-controls-2026-08-01"`

  - `"mid-conversation-system-clear-at-2026-08-21"`

  - `"compact-2026-09-04"`

  - `"inline-tools-2026-09-15"`

  - `"mcp-client-2026-09-15"`

  - `"ce-plugins-2026-09-01"`

  - `"spend-limit-reads-2026-09-26"`

  - `"telemetry-destinations-2026-08-11"`

  - `"webhooks-2026-10-07"`

  - `"admin-user-sign-out-2026-10-08"`

  - `"message-threads-2026-08-12"`

  - `"analytics-usage-cost-2026-08-24"`

  - `"experimental-claude-tag-2026-10-21"`

  - `"admin-ip-allowlist-2026-10-22"`

  - `"ce-claude-code-managed-settings-2026-10-06"`

  - `"ce-connectors-2026-09-16"`

  - `"ce-project-tags-2026-10-09"`

  - `"efs-2026-10-01"`

  - `"google-managed-data-controls-2026-09-01"`

  - `"mcp-client-2026-11-21"`

  - `"platform-efs-attestation-2026-11-05"`

  - `"resumption-2026-10-08"`

  - `"thinking-display-titles-2026-12-01"`

  - `"user-profiles-billing-2026-10-01"`

- `"anthropic-workspace-id": optional string`

  Optional header to select the Workspace for this request. The value is a Workspace ID (for example, `wrkspc_011CZkZaBF1tNoB5wlCeusgy`).

  Only needed for credentials that can act on more than one Workspace. A credential that belongs to a specific Workspace may omit it; if sent, it must match that Workspace.

## Returns

- `data: array of BetaManagedAgentsDeployment`

  List of deployments.

  - `type: "deployment"`

  - `id: string`

    Unique identifier for this deployment.

  - `agent: BetaManagedAgentsAgentReference`

    Reference to the agent this deployment runs, resolved to a concrete version.

    - `type: "agent"`

    - `id: string`

    - `version: number`

      format: int32

  - `archived_at: string or null`

    Time the deployment was archived. Null if not archived.

    format: date-time

  - `async_tools: BetaManagedAgentsSessionAsyncTools`

    Whether the agent can keep working and respond to messages while its tool calls run. Applies to each session created from this deployment.

    - `BetaManagedAgentsSessionAsyncToolsEnabled object`

      The agent can keep working while its tool calls run.

      - `type: "enabled"`

    - `BetaManagedAgentsSessionAsyncToolsDisabled object`

      The agent waits for the results of its tool calls before resuming work.

      - `type: "disabled"`

  - `created_at: string`

    Time the deployment was created.

    format: date-time

  - `description: string or null`

    Description of what the deployment does.

  - `environment_id: string`

    ID of the `environment` where sessions run.

  - `initial_events: array of BetaManagedAgentsDeploymentInitialEvent`

    Events sent to each session immediately after creation.

    - `BetaManagedAgentsDeploymentUserMessageEvent object`

      A user message sent to the session.

      - `type: "user.message"`

      - `content: array of BetaManagedAgentsTextBlock or BetaManagedAgentsImageBlock or BetaManagedAgentsDocumentBlock or BetaManagedAgentsRedactedBlock`

        Array of content blocks for the user message.

        - `BetaManagedAgentsTextBlock object`

          Regular text content.

          - `type: "text"`

          - `text: string`

            The text content.

            minLength: 1

        - `BetaManagedAgentsImageBlock object`

          Image content specified directly as base64 data or as a reference via a URL.

          - `type: "image"`

          - `source: BetaManagedAgentsBase64ImageSource or BetaManagedAgentsURLImageSource or BetaManagedAgentsFileImageSource`

            The source of the image data.

            - `BetaManagedAgentsBase64ImageSource object`

              Base64-encoded image data.

              - `type: "base64"`

              - `data: string`

                Base64-encoded image data.

                minLength: 1

              - `media_type: string`

                MIME type of the image (e.g., "image/png", "image/jpeg", "image/gif", "image/webp").

                minLength: 1

            - `BetaManagedAgentsURLImageSource object`

              Image referenced by URL.

              - `type: "url"`

              - `url: string`

                URL of the image to fetch.

                minLength: 1

            - `BetaManagedAgentsFileImageSource object`

              Image referenced by file ID.

              - `type: "file"`

              - `file_id: string`

                ID of a previously uploaded file.

                minLength: 1

        - `BetaManagedAgentsDocumentBlock object`

          Document content, either specified directly as base64 data, as text, or as a reference via a URL.

          - `type: "document"`

          - `source: BetaManagedAgentsBase64DocumentSource or BetaManagedAgentsPlainTextDocumentSource or BetaManagedAgentsURLDocumentSource or BetaManagedAgentsFileDocumentSource`

            The source of the document data.

            - `BetaManagedAgentsBase64DocumentSource object`

              Base64-encoded document data.

              - `type: "base64"`

              - `data: string`

                Base64-encoded document data.

                minLength: 1

              - `media_type: string`

                MIME type of the document (e.g., "application/pdf").

                minLength: 1

            - `BetaManagedAgentsPlainTextDocumentSource object`

              Plain text document content.

              - `type: "text"`

              - `data: string`

                The plain text content.

                minLength: 1

              - `media_type: "text/plain"`

                MIME type of the text content. Must be "text/plain".

            - `BetaManagedAgentsURLDocumentSource object`

              Document referenced by URL.

              - `type: "url"`

              - `url: string`

                URL of the document to fetch.

                minLength: 1

            - `BetaManagedAgentsFileDocumentSource object`

              Document referenced by file ID.

              - `type: "file"`

              - `file_id: string`

                ID of a previously uploaded file.

                minLength: 1

          - `context: optional string or null`

            Additional context about the document for the model.

          - `title: optional string or null`

            The title of the document.

        - `BetaManagedAgentsRedactedBlock object`

          Placeholder for content withheld by Anthropic model policy.

          - `type: "redacted"`

    - `BetaManagedAgentsDeploymentUserDefineOutcomeEvent object`

      An outcome the agent should work toward. The agent begins work on receipt.

      - `type: "user.define_outcome"`

      - `description: string`

        What the agent should produce. This is the task specification.

      - `rubric: BetaManagedAgentsFileRubric or BetaManagedAgentsTextRubric`

        How to grade the outcome. Text or file reference.

        - `BetaManagedAgentsFileRubric object`

          Rubric referenced by a file uploaded via the Files API.

          - `type: "file"`

          - `file_id: string`

            ID of the rubric file.

        - `BetaManagedAgentsTextRubric object`

          Rubric content provided inline as text.

          - `type: "text"`

          - `content: string`

            Rubric content. Plain text or markdown — the grader treats it as freeform text.

      - `max_iterations: optional number or null`

        Eval→revision cycles before giving up. Default 3, max 20.

        format: int32

    - `BetaManagedAgentsDeploymentSystemMessageEvent object`

      Privileged context for the accompanying turn and all subsequent turns, appended to the session's system context as a `role: "system"` turn rather than replacing the top-level system prompt.

      - `type: "system.message"`

      - `content: array of BetaManagedAgentsSystemContentBlock`

        System content blocks to append. Text-only.

        - `type: "text"`

        - `text: string`

          The text content.

          minLength: 1

  - `metadata: map[string]`

    Arbitrary key-value metadata. Maximum 16 pairs.

  - `name: string`

    Human-readable name.

  - `paused_reason: BetaManagedAgentsDeploymentPausedReason or null`

    Why the deployment is `paused`. Non-null exactly when `status` is `paused`; null otherwise.

    - `BetaManagedAgentsManualDeploymentPausedReason object`

      The caller invoked the pause endpoint on the deployment.

      - `type: "manual"`

    - `BetaManagedAgentsErrorDeploymentPausedReason object`

      A scheduled fire recorded a failed run whose error auto-pauses the deployment.

      - `type: "error"`

      - `error: BetaManagedAgentsDeploymentPausedReasonErrorObject`

        The failed run's error.

        - `BetaManagedAgentsEnvironmentArchivedDeploymentPausedReasonErrorObject object`

          The deployment's environment was archived.

          - `type: "environment_archived_error"`

        - `BetaManagedAgentsAgentArchivedDeploymentPausedReasonErrorObject object`

          The deployment's agent was archived.

          - `type: "agent_archived_error"`

        - `BetaManagedAgentsEnvironmentNotFoundDeploymentPausedReasonErrorObject object`

          The deployment's environment no longer exists.

          - `type: "environment_not_found_error"`

        - `BetaManagedAgentsVaultNotFoundDeploymentPausedReasonErrorObject object`

          A vault referenced by the deployment no longer exists.

          - `type: "vault_not_found_error"`

        - `BetaManagedAgentsFileNotFoundDeploymentPausedReasonErrorObject object`

          A file resource referenced by the deployment no longer exists.

          - `type: "file_not_found_error"`

        - `BetaManagedAgentsSessionResourceNotFoundDeploymentPausedReasonErrorObject object`

          A referenced resource no longer exists and its kind was not reported.

          - `type: "session_resource_not_found_error"`

        - `BetaManagedAgentsWorkspaceArchivedDeploymentPausedReasonErrorObject object`

          The deployment's workspace was archived.

          - `type: "workspace_archived_error"`

        - `BetaManagedAgentsOrganizationDisabledDeploymentPausedReasonErrorObject object`

          The deployment's organization is disabled.

          - `type: "organization_disabled_error"`

        - `BetaManagedAgentsMemoryStoreArchivedDeploymentPausedReasonErrorObject object`

          A memory store referenced by the deployment is archived.

          - `type: "memory_store_archived_error"`

        - `BetaManagedAgentsSkillNotFoundDeploymentPausedReasonErrorObject object`

          A skill referenced by the deployment's agent no longer exists.

          - `type: "skill_not_found_error"`

        - `BetaManagedAgentsVaultArchivedDeploymentPausedReasonErrorObject object`

          A vault referenced by the deployment is archived.

          - `type: "vault_archived_error"`

        - `BetaManagedAgentsUnknownDeploymentPausedReasonErrorObject object`

          An unrecognized error auto-paused the deployment. A fallback variant; matches a run whose `error.type` is `unknown_error`.

          - `type: "unknown_error"`

        - `BetaManagedAgentsSelfHostedResourcesUnsupportedDeploymentPausedReasonErrorObject object`

          The deployment configures resources, but its environment is self-hosted and cannot mount them.

          - `type: "self_hosted_resources_unsupported_error"`

        - `BetaManagedAgentsMCPEgressBlockedDeploymentPausedReasonErrorObject object`

          An MCP server host used by the deployment's agent is blocked by the environment's network policy.

          - `type: "mcp_egress_blocked_error"`

  - `resources: array of BetaManagedAgentsSessionResourceConfig`

    Resources attached to sessions created from this deployment. Echoes the input minus write-only credentials.

    - `BetaManagedAgentsGitHubRepositoryResourceConfig object`

      A GitHub repository mounted into each session's container. The authorization token is write-only and never returned.

      - `type: "github_repository"`

      - `url: string`

        Github URL of the repository

      - `checkout: optional BetaManagedAgentsBranchCheckout or BetaManagedAgentsCommitCheckout or null`

        Branch or commit to check out. Defaults to the repository's default branch.

        - `BetaManagedAgentsBranchCheckout object`

          - `type: "branch"`

          - `name: string`

            Branch name to check out.

            minLength: 1, maxLength: 255

        - `BetaManagedAgentsCommitCheckout object`

          - `type: "commit"`

          - `sha: string`

            Full commit SHA to check out.

            minLength: 7, maxLength: 64, pattern: ^[0-9a-fA-F]+$

      - `mount_path: optional string or null`

        Mount path in the container. Defaults to `/workspace/<repo-name>`.

    - `BetaManagedAgentsFileResourceConfig object`

      A file mounted into each session's container.

      - `type: "file"`

      - `file_id: string`

        ID of a previously uploaded file.

      - `mount_path: optional string or null`

        Mount path in the container. Defaults to `/mnt/session/uploads/<file_id>`.

    - `BetaManagedAgentsMemoryStoreResourceConfig object`

      A memory store attached to each session created from this deployment.

      - `type: "memory_store"`

      - `memory_store_id: string`

        The memory store ID (memstore_...). Must belong to the caller's organization and workspace.

      - `access: optional "read_write" or "read_only" or null`

        Access mode for the mounted store. Defaults to `read_write`. `read_only` mounts the store as a read-only filesystem.

        - `"read_write"`

        - `"read_only"`

      - `instructions: optional string or null`

        Per-attachment guidance for the agent on how to use this store. Rendered into the memory section of the system prompt. Max 4096 chars.

  - `schedule: BetaManagedAgentsSchedule or null`

    Recurring cron schedule. Presence enables scheduled execution; null means manual-only. Includes computed timestamps (next fire times, last run) on the cron variant.

    - `type: "cron"`

    - `expression: string`

      5-field POSIX cron expression: minute hour day-of-month month day-of-week (e.g., "0 9 * * 1-5" for weekdays at 9am). Day-of-week is 0-7 where 0 and 7 both mean Sunday. Extended cron syntax - seconds or year fields, and the special characters L, W, #, and ? - is not supported, nor are predefined shortcuts (@daily).

      minLength: 1, maxLength: 256

    - `timezone: string`

      IANA timezone identifier (e.g., "America/Los_Angeles", "UTC").

      minLength: 1

    - `last_run_at: optional string or null`

      Time the most recent scheduled run actually started. Null until one completes; preserved after the deployment is archived. Manual runs do not update this.

      format: date-time

    - `upcoming_runs_at: optional array of string`

      Up to 5 timestamps of upcoming cron occurrences. Non-empty for active and paused deployments (reflects what the schedule would do if unpaused); empty once the deployment is archived (`archived_at` set). Each fire is offset by a small per-schedule jitter, so a run will actually start at or shortly after its listed time.

  - `status: BetaManagedAgentsDeploymentStatus`

    Computed status of the deployment: `active` or `paused`. Archived deployments report `active` with `archived_at` set.

    - `"active"`

      The deployment is active and can run sessions. Archived deployments also report this status; check `archived_at` to distinguish them.

    - `"paused"`

      The deployment is paused. Autonomous triggers are suppressed; manual runs are still permitted.

  - `updated_at: string`

    Time the deployment was last updated.

    format: date-time

  - `vault_ids: array of string`

    Vault IDs supplying stored credentials for sessions created from this deployment.

  - `budget: optional BetaManagedAgentsBudgetLimit or null`

    Spend ceiling stamped onto each session created from this deployment. Absent when no budget is set.

    - `type: "limit"`

    - `max_list_cost: BetaMonetaryAmount`

      Maximum list cost the session may accrue. List price is used regardless of any negotiated discount, so the cap fires at or before the actual charge.

      - `amount: string`

        Amount in minor units of the currency, as an integer decimal string with no leading zeros: "2500" is $25.00 and "50" is fifty cents. A string rather than a number so no float rounding is ever applied.

        maxLength: 19, pattern: ^(0|[1-9]\d*)$

      - `currency: BetaCurrency`

        Uppercase ISO-4217 currency code. `USD` is the only currency currently supported; the accepted set is closed and grows only when a new currency is priced.

- `next_page: optional string or null`

  Opaque cursor for the next page. Null when no more results.

## Example

```bash
curl https://api.anthropic.com/v1/deployments \
    -H 'anthropic-version: 2026-10-21' \
    -H 'anthropic-beta: managed-agents-2026-04-01' \
    -H "Authorization: Bearer $ANTHROPIC_API_KEY"
```

### Response (200)

```json
{
  "data": [
    {
      "id": "depl_011CZkZcDH3vPqd7xnEfwTai",
      "agent": {
        "id": "agent_011CZkYpogX7uDKUyvBTophP",
        "type": "agent",
        "version": 1
      },
      "archived_at": null,
      "async_tools": {
        "type": "disabled"
      },
      "created_at": "2026-03-15T10:00:00Z",
      "description": "Compiles yesterday's orders into a report every weekday morning.",
      "environment_id": "env_011CZkZ9X2dpNyB7HsEFoRfW",
      "initial_events": [
        {
          "content": [
            {
              "text": "Compile yesterday's orders into report.md.",
              "type": "text"
            }
          ],
          "type": "user.message"
        }
      ],
      "metadata": {},
      "name": "Daily order report",
      "paused_reason": null,
      "resources": [],
      "schedule": {
        "expression": "0 9 * * 1-5",
        "timezone": "America/Los_Angeles",
        "type": "cron",
        "last_run_at": "2026-03-16T16:00:09Z",
        "upcoming_runs_at": [
          "2026-03-17T16:00:00Z",
          "2026-03-18T16:00:00Z"
        ]
      },
      "status": "active",
      "type": "deployment",
      "updated_at": "2026-03-15T10:00:00Z",
      "vault_ids": [
        "vlt_011CZkZDLs7fYzm1hXNPeRjv"
      ],
      "budget": {
        "max_list_cost": {
          "amount": "2500",
          "currency": "USD"
        },
        "type": "limit"
      }
    }
  ],
  "next_page": "page_MjAyNS0wNS0xNFQwMDowMDowMFo="
}
```

## Example (Claude Platform on AWS)

```bash
curl https://aws-external-anthropic.$AWS_REGION.api.aws/v1/deployments \
    -H 'anthropic-version: 2026-10-21' \
    -H 'anthropic-beta: managed-agents-2026-04-01' \
    --aws-sigv4 "aws:amz:$AWS_REGION:aws-external-anthropic" \
    --user "$AWS_ACCESS_KEY_ID:$AWS_SECRET_ACCESS_KEY" \
    -H "x-amz-security-token: $AWS_SESSION_TOKEN" \
    -H "anthropic-workspace-id: $ANTHROPIC_AWS_WORKSPACE_ID"
```

## Example (Google Cloud, Anthropic managed)

```bash
curl https://claude.googleapis.com/v1/projects/$ANTHROPIC_GOOGLE_CLOUD_PROJECT/locations/global/workspaces/$ANTHROPIC_GOOGLE_CLOUD_WORKSPACE_ID/invoke/v1/deployments \
    -H 'anthropic-version: 2026-10-21' \
    -H 'anthropic-beta: managed-agents-2026-04-01' \
    -H "Authorization: Bearer $(gcloud auth application-default print-access-token)"
```