---
title: List Dreams
url: https://platform.claude.com/docs/en/api/beta/dreams/list
---

# List Dreams

**GET** `/v1/dreams`

List the dreams in the workspace, newest first.

Archived dreams are left out unless `include_archived` is `true`.

See the [Dreams guide](https://platform.claude.com/docs/en/managed-agents/dreams?sdk=http#list-dreams) for how to page through dreams.

## Query parameters

- `"created_at[gt]": optional string`

  Return only dreams created after this time (exclusive), in RFC 3339.

  format: date-time

- `"created_at[lt]": optional string`

  Return only dreams created before this time (exclusive), in RFC 3339.

  format: date-time

- `include_archived: optional boolean`

  Whether to include archived dreams. Defaults to `false`.

- `limit: optional number`

  The maximum number of dreams to return, from 1 to 100. Defaults to 20.

  format: int32, maximum: 100

- `page: optional string`

  The cursor for the page to return, taken from `next_page` in a previous response.

  Leave it out to get the first page.

- `"statuses[]": optional array of BetaDreamStatus`

  Return only dreams that have one of these statuses.

  Repeat the parameter to give more than one status. Leave it out to return dreams of every status.

  - `"pending"`

    The dream is waiting to start and hasn't read its inputs yet.

    `outputs` is empty and every `usage` count is zero.

  - `"running"`

    The dream is reading its inputs and writing its result.

    `usage` updates while the dream has this status.

  - `"completed"`

    The dream finished and its output memory store holds the complete result.

  - `"failed"`

    The dream stopped with an error, which `error` describes.

    If `outputs` references a memory store, that memory store keeps what the dream wrote before it stopped.

  - `"canceled"`

    A cancel request stopped the dream before it reached `completed` or `failed`.

    If `outputs` references a memory store, that memory store keeps what the dream wrote. `usage` can keep changing after the cancel.

## Headers

- `"anthropic-version": optional string`

  The version of the Claude API you want to use.

  Read more about versioning and our version history [here](https://platform.claude.com/docs/en/api/versioning?sdk=http).

- `"anthropic-beta": optional array of AnthropicBeta`

  This endpoint is in beta: requests must send `dreaming-2026-04-21` in this header.

  - `string`

  - `"computer-use-2024-10-22"`

  - `"computer-use-2025-01-24"`

  - `"output-128k-2025-02-19"`

  - `"mcp-client-2025-04-04"`

  - `"mcp-client-2025-11-20"`

  - `"dev-full-thinking-2025-05-14"`

  - `"interleaved-thinking-2025-05-14"`

  - `"code-execution-2025-05-22"`

  - `"context-1m-2025-08-07"`

  - `"context-management-2025-06-27"`

  - `"model-context-window-exceeded-2025-08-26"`

  - `"fast-mode-2026-02-01"`

  - `"output-300k-2026-03-24"`

  - `"user-profiles-2026-03-24"`

  - `"user-profiles-2026-08-18"`

  - `"user-profiles-2026-09-04"`

  - `"advisor-tool-2026-03-01"`

  - `"managed-agents-2026-04-01"`

  - `"dreaming-2026-04-21"`

  - `"thinking-token-count-2026-05-13"`

  - `"server-side-fallback-2026-06-01"`

  - `"server-side-fallback-2026-07-01"`

  - `"fallback-credit-2026-06-01"`

  - `"fallback-credit-2026-07-01"`

  - `"agent-memory-2026-07-22"`

  - `"mid-conversation-tool-changes-2026-07-01"`

  - `"compact-2026-01-12"`

  - `"computer-use-2025-11-24"`

  - `"mcp-tunnels-2026-06-22"`

  - `"structured-outputs-2025-11-13"`

  - `"task-budgets-2026-03-13"`

  - `"thinking-display-updates-2026-08-18"`

  - `"mid-conversation-output-config-2026-07-01"`

  - `"thinking-binding-controls-2026-08-01"`

  - `"mid-conversation-system-clear-at-2026-08-21"`

  - `"compact-2026-09-04"`

  - `"inline-tools-2026-09-15"`

  - `"mcp-client-2026-09-15"`

  - `"ce-plugins-2026-09-01"`

  - `"spend-limit-reads-2026-09-26"`

  - `"telemetry-destinations-2026-08-11"`

  - `"webhooks-2026-10-07"`

  - `"admin-user-sign-out-2026-10-08"`

  - `"message-threads-2026-08-12"`

  - `"analytics-usage-cost-2026-08-24"`

  - `"experimental-claude-tag-2026-10-21"`

  - `"admin-ip-allowlist-2026-10-22"`

  - `"ce-claude-code-managed-settings-2026-10-06"`

  - `"ce-connectors-2026-09-16"`

  - `"ce-project-tags-2026-10-09"`

  - `"efs-2026-10-01"`

  - `"google-managed-data-controls-2026-09-01"`

  - `"mcp-client-2026-11-21"`

  - `"platform-efs-attestation-2026-11-05"`

  - `"resumption-2026-10-08"`

  - `"thinking-display-titles-2026-12-01"`

  - `"user-profiles-billing-2026-10-01"`

- `"anthropic-workspace-id": optional string`

  Optional header to select the Workspace for this request. The value is a Workspace ID (for example, `wrkspc_011CZkZaBF1tNoB5wlCeusgy`).

  Only needed for credentials that can act on more than one Workspace. A credential that belongs to a specific Workspace may omit it; if sent, it must match that Workspace.

## Returns

- `data: array of BetaDream`

  The dreams on this page, newest first.

  - `type: "dream"`

  - `id: string`

    The unique ID of the dream (`drm_...`).

  - `archived_at: string or null`

    When the dream was archived, in RFC 3339, or `null` if it hasn't been archived.

    format: date-time

  - `created_at: string`

    When the dream was created, in RFC 3339.

    Lists of dreams are sorted by this time, newest first.

    format: date-time

  - `ended_at: string or null`

    When the dream reached `completed`, `failed`, or `canceled`, in RFC 3339, or `null` if it is still `pending` or `running`.

    format: date-time

  - `error: BetaDreamErrorObject or null`

    Why the dream failed, or `null` if `status` isn't `failed`.

    - `type: string`

      A code for why the dream failed, such as `timeout` or `internal_error`.

      The [Dreams guide](https://platform.claude.com/docs/en/managed-agents/dreams?sdk=http#errors) lists common error codes and when they occur.

    - `message: string`

      A human-readable explanation of why the dream failed.

  - `inputs: array of BetaDreamInput`

    The sources that the dream reads, from the request that created it.

    - `BetaDreamMemoryStoreInput object`

      The memory store that a dream reads, given as an entry in `inputs`.

      With `output_behavior` set to `update_existing`, the dream writes its result into this memory store. Otherwise the dream doesn't change it.

      - `type: "memory_store"`

      - `memory_store_id: string`

        The ID of the memory store for the dream to read (`memstore_...`).

        The memory store must be in the same workspace as the dream and must not be archived.

        minLength: 1

    - `BetaDreamSessionsInput object`

      The sessions that a dream reads, given as an entry in `inputs`.

      - `type: "sessions"`

      - `session_ids: array of string`

        The IDs of the sessions whose transcripts the dream reads (`sesn_...`).

        Give 1 to 100 IDs, with no duplicates. Each session must be in the same workspace as the dream. Responses list the IDs in sorted order.

  - `instructions: string or null`

    The guidance given when the dream was created, or `null` if none was given.

  - `model: BetaDreamModelConfig`

    The model that runs a dream, from the request that created it.

    The dream uses this model for all of its work. The response always gives the model as an object, even if the request gave only a model ID.

    - `id: string`

      The ID of the model that runs the dream, as given in the request that created it.

      minLength: 1, maxLength: 256

    - `speed: optional "standard" or "fast"`

      How fast the model generates output for the dream. Always `standard`.

      - `"standard"`

      - `"fast"`

  - `output_behavior: BetaOutputBehavior`

    Where the dream writes its result, as set in the request that created the dream. If that request left out `output_behavior`, the dream used the `create_new` behavior.

    - `BetaOutputBehaviorCreateNew object`

      Write the result to a new memory store that starts as a copy of the input memory store. This is the default.

      The new memory store is in the same workspace as the dream. The dream doesn't change the input memory store.

      - `type: "create_new"`

    - `BetaOutputBehaviorUpdateExisting object`

      Write the result into the input memory store instead of a new memory store.

      The credential must be allowed to write memory stores, or the request returns a 403 error. While another `update_existing` dream on the same memory store hasn't fully stopped, the request returns a 409 error.

      - `type: "update_existing"`

      - `memory_store_id: string`

        The ID of the memory store for the dream to write its result to (`memstore_...`). It must be the memory store in the `memory_store` entry of `inputs`.

        minLength: 1

  - `outputs: array of BetaDreamOutput`

    The memory store that holds the dream's result, as a one-item array, or an empty array until the dream records that memory store.

    The array is empty while the dream is `pending` and for a short time after it starts `running`. It can stay empty if the dream fails or is canceled before then. The memory store holds the complete result only once `status` is `completed`.

    See the [Dreams guide](https://platform.claude.com/docs/en/managed-agents/dreams?sdk=http#use-the-output) for how to review and use the result.

    - `type: "memory_store"`

    - `memory_store_id: string`

      The ID of the memory store that the dream writes its result to (`memstore_...`).

      With `output_behavior` set to `create_new`, this is a new memory store. With `update_existing`, it is the input memory store.

  - `session_id: string or null`

    The ID of the session that runs the dream (`sesn_...`), or `null` if that session hasn't started.

    Stream that session's events to follow what the dream reads and writes.

    See the [Dreams guide](https://platform.claude.com/docs/en/managed-agents/dreams?sdk=http#watch-the-pipeline-run) for how to watch a running dream.

  - `status: BetaDreamStatus`

    Where a dream is in its lifecycle.

    `completed`, `failed`, and `canceled` are final: once a dream has one of these statuses, its status doesn't change again.

    See the [Dreams guide](https://platform.claude.com/docs/en/managed-agents/dreams?sdk=http#lifecycle) for what each status means.

    - `"pending"`

      The dream is waiting to start and hasn't read its inputs yet.

      `outputs` is empty and every `usage` count is zero.

    - `"running"`

      The dream is reading its inputs and writing its result.

      `usage` updates while the dream has this status.

    - `"completed"`

      The dream finished and its output memory store holds the complete result.

    - `"failed"`

      The dream stopped with an error, which `error` describes.

      If `outputs` references a memory store, that memory store keeps what the dream wrote before it stopped.

    - `"canceled"`

      A cancel request stopped the dream before it reached `completed` or `failed`.

      If `outputs` references a memory store, that memory store keeps what the dream wrote. `usage` can keep changing after the cancel.

  - `usage: BetaDreamUsage`

    The dream's token counts, which stop changing once its `status` is `completed` or `failed`. After a cancel, they can keep changing.

    - `cache_creation_input_tokens: number`

      The dream's input tokens that were written to the prompt cache, for both the 5-minute and 1-hour cache durations.

      format: int32

    - `cache_read_input_tokens: number`

      The dream's input tokens that were read from the prompt cache.

      format: int32

    - `input_tokens: number`

      The dream's input tokens that weren't read from or written to the prompt cache.

      format: int32

    - `output_tokens: number`

      The tokens that the model generated for the dream.

      format: int32

- `next_page: string or null`

  The cursor for the next page, or `null` if this is the last page.

  Pass it as `page` to get the next page.

## Example

```bash
curl https://api.anthropic.com/v1/dreams \
    -H 'anthropic-version: 2026-10-21' \
    -H 'anthropic-beta: dreaming-2026-04-21' \
    -H "Authorization: Bearer $ANTHROPIC_API_KEY"
```

### Response (200)

```json
{
  "data": [
    {
      "id": "id",
      "archived_at": "2019-12-27T18:11:19.117Z",
      "created_at": "2019-12-27T18:11:19.117Z",
      "ended_at": "2019-12-27T18:11:19.117Z",
      "error": {
        "message": "message",
        "type": "type"
      },
      "inputs": [
        {
          "memory_store_id": "x",
          "type": "memory_store"
        }
      ],
      "instructions": "instructions",
      "model": {
        "id": "x",
        "speed": "standard"
      },
      "output_behavior": {
        "type": "create_new"
      },
      "outputs": [
        {
          "memory_store_id": "memory_store_id",
          "type": "memory_store"
        }
      ],
      "session_id": "session_id",
      "status": "pending",
      "type": "dream",
      "usage": {
        "cache_creation_input_tokens": 0,
        "cache_read_input_tokens": 0,
        "input_tokens": 0,
        "output_tokens": 0
      }
    }
  ],
  "next_page": "next_page"
}
```

## Example (Claude Platform on AWS)

```bash
curl https://aws-external-anthropic.$AWS_REGION.api.aws/v1/dreams \
    -H 'anthropic-version: 2026-10-21' \
    -H 'anthropic-beta: dreaming-2026-04-21' \
    --aws-sigv4 "aws:amz:$AWS_REGION:aws-external-anthropic" \
    --user "$AWS_ACCESS_KEY_ID:$AWS_SECRET_ACCESS_KEY" \
    -H "x-amz-security-token: $AWS_SESSION_TOKEN" \
    -H "anthropic-workspace-id: $ANTHROPIC_AWS_WORKSPACE_ID"
```

## Example (Google Cloud, Anthropic managed)

```bash
curl https://claude.googleapis.com/v1/projects/$ANTHROPIC_GOOGLE_CLOUD_PROJECT/locations/global/workspaces/$ANTHROPIC_GOOGLE_CLOUD_WORKSPACE_ID/invoke/v1/dreams \
    -H 'anthropic-version: 2026-10-21' \
    -H 'anthropic-beta: dreaming-2026-04-21' \
    -H "Authorization: Bearer $(gcloud auth application-default print-access-token)"
```