---
title: List Effective Spend Limits
url: https://platform.claude.com/docs/en/api/beta/organization/spend_limits/effective/list
---

# List Effective Spend Limits

**GET** `/v1/organizations/spend_limits/effective`

List each member's effective spend limit and period-to-date spend.

Returns one row per (member, period) the member resolves a spend limit
for, with the `source` scope the spend limit was inherited from.
Paginates by member, so a member's periods never split across pages.
Supported for Claude Enterprise organizations only, not for Claude Console
organizations.

## Query parameters

- `limit: optional number`

  Maximum number of members per page. A member's period rows never split across pages, so a page may carry more rows than this. Defaults to `20`.

  default: 20, minimum: 1, maximum: 1000

- `page: optional string`

  Opaque cursor from a previous response's `next_page` field.

- `"period[]": optional array of BetaSpendLimitPeriod`

  Restrict the report to these limit periods. Omit to return one row per period each member resolves a spend limit for.

  maxItems: 3

  - `"daily"`

  - `"monthly"`

  - `"weekly"`

- `"user_ids[]": optional array of string`

  Restrict the report to these members, by tagged user ID (`user_...`). At most 100 entries.

  maxItems: 100

## Headers

- `"anthropic-version": optional string`

  The version of the Claude API you want to use.

  Read more about versioning and our version history [here](https://platform.claude.com/docs/en/api/versioning?sdk=http).

## Returns

- `data: array of BetaSpendSummary`

  - `actor: BetaSpendLimitUserActor or BetaSpendLimitScopedAPIKeyActor`

    - `BetaSpendLimitUserActor object`

      A user within the organization. `name` and `email_address` are
      null when the underlying account is unavailable or has been deleted;
      `deleted` is true only for deleted accounts.

      - `type: "user_actor"`

        Actor type. Always `user_actor`.

        default: user_actor

      - `deleted: boolean`

        True only when the underlying account has been deleted.

        default: false

      - `email_address: string or null`

        The user's email address. Null when the account is unavailable or has been deleted.

      - `name: string or null`

        The user's current display name. Null when the account is unavailable, has been deleted, or has no name set.

      - `user_id: string`

        Tagged ID of the user.

    - `BetaSpendLimitScopedAPIKeyActor object`

      A scoped Admin API key acting on behalf of the organization.

      - `type: "scoped_api_key_actor"`

        default: scoped_api_key_actor

      - `scoped_api_key_id: string`

  - `amount: string or null`

    Effective limit amount as a non-negative integer decimal string in the minor unit of `currency` (cents for USD). `null` means no limit applies for this row's `period` — each period resolves independently, so another period may still cap this member.

  - `auto_raise: BetaSpendLimitAutoRaise or null`

    The `auto_raise` of the limit that `spend_limit_id` identifies: `null` unless `source` is the member's own per-user limit (type `user`) and that limit has an automatic raise.

    - `expires_at: string`

      RFC 3339 datetime at which the raise expires: the start of the limit's next period. The limit keeps the raised amount until Anthropic reverts it some time later, so this can be in the past.

      format: date-time

    - `reverts_to: BetaSpendLimitAutoRaiseRevertsTo`

      What the revert does: restore the member's earlier per-user amount, or remove this limit so an inherited one applies again.

      - `BetaSpendLimitAutoRaiseRevertsToAmount object`

        The member had a per-user limit before the raise. The revert restores
        this amount.

        - `type: "amount"`

          Always `amount` for this variant.

          default: amount

        - `amount: string`

          The per-user limit the member had before the raise, as a non-negative integer decimal string in the minor unit of the limit's `currency`.

      - `BetaSpendLimitAutoRaiseRevertsToInherited object`

        The member had no per-user limit for this period before the raise. The
        revert removes this limit, and any inherited limit applies again.

        - `type: "inherited"`

          Always `inherited` for this variant.

          default: inherited

    - `spend_limit_increase_request_id: string`

      Tagged ID (`slir_...`) of the spend-limit increase request whose automatic approval set this limit.

  - `currency: string`

    ISO 4217 code of the organization's billing currency; the unit for `amount` and `period_to_date_spend`.

  - `period: BetaSpendLimitPeriod`

    Period this row's effective limit and spend are reported for.

    - `"daily"`

    - `"monthly"`

    - `"weekly"`

  - `period_to_date_spend: string`

    The member's spend so far in the current period, as a non-negative decimal string in the minor unit of `currency` (cents for USD). May carry fractional minor units up to three decimal places (e.g. `"12050.5"`) — metered usage is not rounded to whole cents. Reads as `"0"` when the spend reading is temporarily unavailable.

  - `scope: BetaSpendLimitUserScope or BetaSpendLimitSeatTierScope or BetaSpendLimitRBACGroupScope or 4 more`

    - `BetaSpendLimitUserScope object`

      Scope selecting a single member of the organization.

      - `type: "user"`

        Scope type. Always `user` for this scope.

        default: user

      - `user_id: string`

        Tagged ID of the member the spend limit applies to.

    - `BetaSpendLimitSeatTierScope object`

      - `type: "seat_tier"`

        default: seat_tier

      - `seat_tier: string`

    - `BetaSpendLimitRBACGroupScope object`

      - `type: "rbac_group"`

        default: rbac_group

      - `rbac_group_id: string`

    - `BetaSpendLimitOrganizationServiceScope object`

      - `type: "organization_service"`

        default: organization_service

      - `service: string`

    - `BetaSpendLimitOrganizationScope object`

      - `type: "organization"`

        default: organization

    - `BetaSpendLimitWorkspaceScope object`

      Scope selecting one workspace of a Claude Console organization.

      - `type: "workspace"`

        Scope type. Always `workspace` for this scope.

        default: workspace

      - `workspace_id: string`

        Tagged ID of the workspace the spend limit applies to.

    - `BetaSpendLimitUsageTierScope object`

      Scope of the monthly spend cap Anthropic sets for a Claude Console
      organization from its usage tier, or a higher cap Anthropic granted the
      organization. Read-only; its `created_at` and `updated_at` are the
      organization's creation time, so `amount` can change while `updated_at` stays
      the same.

      - `type: "usage_tier"`

        Scope type. Always `usage_tier` for this scope.

        default: usage_tier

  - `source: BetaSpendLimitUserScope or BetaSpendLimitSeatTierScope or BetaSpendLimitRBACGroupScope or 4 more`

    - `BetaSpendLimitUserScope object`

      Scope selecting a single member of the organization.

    - `BetaSpendLimitSeatTierScope object`

    - `BetaSpendLimitRBACGroupScope object`

    - `BetaSpendLimitOrganizationServiceScope object`

    - `BetaSpendLimitOrganizationScope object`

    - `BetaSpendLimitWorkspaceScope object`

      Scope selecting one workspace of a Claude Console organization.

    - `BetaSpendLimitUsageTierScope object`

      Scope of the monthly spend cap Anthropic sets for a Claude Console
      organization from its usage tier, or a higher cap Anthropic granted the
      organization. Read-only; its `created_at` and `updated_at` are the
      organization's creation time, so `amount` can change while `updated_at` stays
      the same.

  - `spend_limit_id: string`

- `next_page: string or null`

## Errors

Any method can also return the general [HTTP errors](https://platform.claude.com/docs/en/api/errors?sdk=http).

Each code below is the value of `error.details.error_code` in the response body.

- `organization_type_not_supported` (HTTP status 400)

  The endpoint does not support the organization's type. Each endpoint's description says which organization types it supports.

## Example

```bash
curl https://api.anthropic.com/v1/organizations/spend_limits/effective \
    -H 'anthropic-version: 2026-10-21' \
    -H "Authorization: Bearer $ANTHROPIC_API_KEY"
```

### Response (200)

```json
{
  "data": [
    {
      "actor": {
        "deleted": true,
        "email_address": "email_address",
        "name": "name",
        "type": "user_actor",
        "user_id": "user_01WxYzAbCdEfGhJkMnPqRsTu"
      },
      "amount": "50000",
      "auto_raise": {
        "expires_at": "2019-12-27T18:11:19.117Z",
        "reverts_to": {
          "amount": "50000",
          "type": "amount"
        },
        "spend_limit_increase_request_id": "spend_limit_increase_request_id"
      },
      "currency": "USD",
      "period": "daily",
      "period_to_date_spend": "12050.5",
      "scope": {
        "type": "user",
        "user_id": "user_01WxYzAbCdEfGhJkMnPqRsTu"
      },
      "source": {
        "type": "user",
        "user_id": "user_01WxYzAbCdEfGhJkMnPqRsTu"
      },
      "spend_limit_id": "spend_limit_id"
    }
  ],
  "next_page": "next_page"
}
```