---
title: List Eligibility Lists
url: https://platform.claude.com/docs/en/api/beta/user_profiles/eligibility_lists/list
---

# List Eligibility Lists

**GET** `/v1/user_profiles/eligibility_lists`

List the versions of the eligibility list that `policy` names, newest first. To learn whether the newest version has changed from the one you hold, send `limit=1` and compare the `id`. Only platforms that Anthropic has approved for this can call it.

## Query parameters

- `policy: string`

  The policy attestation key that names the list. A value that names no list returns no versions.

- `limit: optional number`

  The maximum number of versions to return, from 1 to 1000. Defaults to 20.

  format: int32, maximum: 1000

- `page: optional string`

  The cursor for the page to return, taken from `next_page` in a previous response.

  Leave it out to get the first page.

## Headers

- `"anthropic-version": optional string`

  The version of the Claude API you want to use.

  Read more about versioning and our version history [here](https://platform.claude.com/docs/en/api/versioning?sdk=http).

- `"anthropic-beta": optional array of AnthropicBeta`

  This endpoint is in beta: requests must send `platform-efs-attestation-2026-11-05` in this header.

  - `string`

  - `"computer-use-2024-10-22"`

  - `"computer-use-2025-01-24"`

  - `"output-128k-2025-02-19"`

  - `"mcp-client-2025-04-04"`

  - `"mcp-client-2025-11-20"`

  - `"dev-full-thinking-2025-05-14"`

  - `"interleaved-thinking-2025-05-14"`

  - `"code-execution-2025-05-22"`

  - `"context-1m-2025-08-07"`

  - `"context-management-2025-06-27"`

  - `"model-context-window-exceeded-2025-08-26"`

  - `"fast-mode-2026-02-01"`

  - `"output-300k-2026-03-24"`

  - `"user-profiles-2026-03-24"`

  - `"user-profiles-2026-08-18"`

  - `"user-profiles-2026-09-04"`

  - `"advisor-tool-2026-03-01"`

  - `"managed-agents-2026-04-01"`

  - `"dreaming-2026-04-21"`

  - `"thinking-token-count-2026-05-13"`

  - `"server-side-fallback-2026-06-01"`

  - `"server-side-fallback-2026-07-01"`

  - `"fallback-credit-2026-06-01"`

  - `"fallback-credit-2026-07-01"`

  - `"agent-memory-2026-07-22"`

  - `"mid-conversation-tool-changes-2026-07-01"`

  - `"compact-2026-01-12"`

  - `"computer-use-2025-11-24"`

  - `"mcp-tunnels-2026-06-22"`

  - `"structured-outputs-2025-11-13"`

  - `"task-budgets-2026-03-13"`

  - `"thinking-display-updates-2026-08-18"`

  - `"mid-conversation-output-config-2026-07-01"`

  - `"thinking-binding-controls-2026-08-01"`

  - `"mid-conversation-system-clear-at-2026-08-21"`

  - `"compact-2026-09-04"`

  - `"inline-tools-2026-09-15"`

  - `"mcp-client-2026-09-15"`

  - `"ce-plugins-2026-09-01"`

  - `"spend-limit-reads-2026-09-26"`

  - `"telemetry-destinations-2026-08-11"`

  - `"webhooks-2026-10-07"`

  - `"admin-user-sign-out-2026-10-08"`

  - `"message-threads-2026-08-12"`

  - `"analytics-usage-cost-2026-08-24"`

  - `"experimental-claude-tag-2026-10-21"`

  - `"admin-ip-allowlist-2026-10-22"`

  - `"ce-claude-code-managed-settings-2026-10-06"`

  - `"ce-connectors-2026-09-16"`

  - `"ce-project-tags-2026-10-09"`

  - `"efs-2026-10-01"`

  - `"google-managed-data-controls-2026-09-01"`

  - `"mcp-client-2026-11-21"`

  - `"platform-efs-attestation-2026-11-05"`

  - `"resumption-2026-10-08"`

  - `"thinking-display-titles-2026-12-01"`

  - `"user-profiles-billing-2026-10-01"`

- `"anthropic-workspace-id": optional string`

  Optional header to select the Workspace for this request. The value is a Workspace ID (for example, `wrkspc_011CZkZaBF1tNoB5wlCeusgy`).

  Only needed for credentials that can act on more than one Workspace. A credential that belongs to a specific Workspace may omit it; if sent, it must match that Workspace.

## Returns

- `data: array of BetaEligibilityList`

  Versions on this page.

  - `type: "eligibility_list"`

    Object type. Always `eligibility_list`.

  - `id: string`

    Unique identifier for this version, prefixed `elst_`. Each version of a list has a new one.

  - `created_at: string`

    When Anthropic published this version, in RFC 3339 format.

    format: date-time

  - `file: BetaEligibilityListFile`

    The length and hash of this version's file, for checking a downloaded copy.

    - `sha256: string`

      The SHA-256 of the file's bytes, as 64 lowercase hexadecimal characters.

    - `size_bytes: number`

      The file's length in bytes.

      format: int32

  - `policy: string`

    The policy attestation key that names this version's list.

- `next_page: string or null`

  Cursor for the next page, or `null` when there are no more results.

## Errors

Any method can also return the general [HTTP errors](https://platform.claude.com/docs/en/api/errors?sdk=http).

Each code below is the value of `error.details.error_code` in the response body.

- `authorization_check_unavailable` (HTTP status 503)

  One of the organization's approvals from Anthropic could not be read right now, so nothing was done. Retry, after the `Retry-After` delay if the response gives one.

## Example

```bash
curl -G https://api.anthropic.com/v1/user_profiles/eligibility_lists \
    -H 'anthropic-version: 2026-10-21' \
    -H 'anthropic-beta: platform-efs-attestation-2026-11-05' \
    -H "Authorization: Bearer $ANTHROPIC_API_KEY" \
    -d 'policy=policy'
```

### Response (200)

```json
{
  "data": [
    {
      "id": "elst_011CZkZEw1jJdr7oATSiWoB2",
      "created_at": "2026-11-20T17:00:00Z",
      "file": {
        "sha256": "9f86d081884c7d659a2feaa0c55ad015a3bf4f1b2b0b822cd15d6c15b0f00a08",
        "size_bytes": 5641440
      },
      "policy": "efs_edc_20261119",
      "type": "eligibility_list"
    }
  ],
  "next_page": "next_page"
}
```

## Example (Claude Platform on AWS)

```bash
curl -G https://aws-external-anthropic.$AWS_REGION.api.aws/v1/user_profiles/eligibility_lists \
    -H 'anthropic-version: 2026-10-21' \
    -H 'anthropic-beta: platform-efs-attestation-2026-11-05' \
    --aws-sigv4 "aws:amz:$AWS_REGION:aws-external-anthropic" \
    --user "$AWS_ACCESS_KEY_ID:$AWS_SECRET_ACCESS_KEY" \
    -H "x-amz-security-token: $AWS_SESSION_TOKEN" \
    -H "anthropic-workspace-id: $ANTHROPIC_AWS_WORKSPACE_ID" \
    -d 'policy=policy'
```

## Example (Google Cloud, Anthropic managed)

```bash
curl -G https://claude.googleapis.com/v1/projects/$ANTHROPIC_GOOGLE_CLOUD_PROJECT/locations/global/claudeOrganization/invoke/v1/user_profiles/eligibility_lists \
    -H 'anthropic-version: 2026-10-21' \
    -H 'anthropic-beta: platform-efs-attestation-2026-11-05' \
    -H "Authorization: Bearer $(gcloud auth application-default print-access-token)" \
    -d 'policy=policy'
```