---
title: List Environments
url: https://platform.claude.com/docs/en/api/beta/environments/list
---

# List Environments

**GET** `/v1/environments`

List environments with pagination support.

## Query parameters

- `include_archived: optional boolean`

  Include archived environments in the response

  default: false

- `limit: optional number`

  Maximum number of environments to return

  default: 20, minimum: 1, maximum: 1000

- `page: optional string`

  Opaque cursor from previous response for pagination. Pass the `next_page` value from the previous response.

## Headers

- `"anthropic-version": optional string`

  The version of the Claude API you want to use.

  Read more about versioning and our version history [here](https://platform.claude.com/docs/en/api/versioning?sdk=http).

- `"anthropic-beta": optional array of AnthropicBeta`

  Optional header to specify the beta version(s) you want to use.

  - `string`

  - `"computer-use-2024-10-22"`

  - `"computer-use-2025-01-24"`

  - `"output-128k-2025-02-19"`

  - `"mcp-client-2025-04-04"`

  - `"mcp-client-2025-11-20"`

  - `"dev-full-thinking-2025-05-14"`

  - `"interleaved-thinking-2025-05-14"`

  - `"code-execution-2025-05-22"`

  - `"context-1m-2025-08-07"`

  - `"context-management-2025-06-27"`

  - `"model-context-window-exceeded-2025-08-26"`

  - `"fast-mode-2026-02-01"`

  - `"output-300k-2026-03-24"`

  - `"user-profiles-2026-03-24"`

  - `"user-profiles-2026-08-18"`

  - `"user-profiles-2026-09-04"`

  - `"advisor-tool-2026-03-01"`

  - `"managed-agents-2026-04-01"`

  - `"dreaming-2026-04-21"`

  - `"thinking-token-count-2026-05-13"`

  - `"server-side-fallback-2026-06-01"`

  - `"server-side-fallback-2026-07-01"`

  - `"fallback-credit-2026-06-01"`

  - `"fallback-credit-2026-07-01"`

  - `"agent-memory-2026-07-22"`

  - `"mid-conversation-tool-changes-2026-07-01"`

  - `"compact-2026-01-12"`

  - `"computer-use-2025-11-24"`

  - `"mcp-tunnels-2026-06-22"`

  - `"structured-outputs-2025-11-13"`

  - `"task-budgets-2026-03-13"`

  - `"thinking-display-updates-2026-08-18"`

  - `"mid-conversation-output-config-2026-07-01"`

  - `"thinking-binding-controls-2026-08-01"`

  - `"mid-conversation-system-clear-at-2026-08-21"`

  - `"compact-2026-09-04"`

  - `"inline-tools-2026-09-15"`

  - `"mcp-client-2026-09-15"`

  - `"ce-plugins-2026-09-01"`

  - `"spend-limit-reads-2026-09-26"`

  - `"telemetry-destinations-2026-08-11"`

  - `"webhooks-2026-10-07"`

  - `"admin-user-sign-out-2026-10-08"`

  - `"message-threads-2026-08-12"`

  - `"analytics-usage-cost-2026-08-24"`

  - `"experimental-claude-tag-2026-10-21"`

  - `"admin-ip-allowlist-2026-10-22"`

  - `"ce-claude-code-managed-settings-2026-10-06"`

  - `"ce-connectors-2026-09-16"`

  - `"ce-project-tags-2026-10-09"`

  - `"efs-2026-10-01"`

  - `"google-managed-data-controls-2026-09-01"`

  - `"mcp-client-2026-11-21"`

  - `"platform-efs-attestation-2026-11-05"`

  - `"resumption-2026-10-08"`

  - `"thinking-display-titles-2026-12-01"`

  - `"user-profiles-billing-2026-10-01"`

- `"anthropic-workspace-id": optional string`

  Optional header to select the Workspace for this request. The value is a Workspace ID (for example, `wrkspc_011CZkZaBF1tNoB5wlCeusgy`).

  Only needed for credentials that can act on more than one Workspace. A credential that belongs to a specific Workspace may omit it; if sent, it must match that Workspace.

## Returns

- `data: array of BetaEnvironment`

  List of environments.

  - `type: "environment"`

    The type of object (always 'environment')

    default: environment

  - `id: string`

    Environment identifier (e.g., 'env_...')

  - `archived_at: string or null`

    RFC 3339 timestamp when environment was archived, or null if not archived

  - `config: BetaCloudConfig or BetaSelfHostedConfig`

    Environment configuration (either Anthropic Cloud or self-hosted)

    - `BetaCloudConfig object`

      `cloud` environment configuration.

      - `type: "cloud"`

        Environment type

      - `networking: BetaUnrestrictedNetwork or BetaLimitedNetwork`

        Network configuration policy.

        - `BetaUnrestrictedNetwork object`

          Unrestricted network access.

          - `type: "unrestricted"`

            Network policy type

        - `BetaLimitedNetwork object`

          Limited network access.

          - `type: "limited"`

            Network policy type

          - `allow_mcp_servers: boolean`

            Permits outbound access to MCP server endpoints configured on the agent, beyond those listed in the `allowed_hosts` array.

          - `allow_package_managers: boolean`

            Permits outbound access to public package registries (PyPI, npm, etc.) beyond those listed in the `allowed_hosts` array.

          - `allowed_hosts: array of string`

            Specifies domains the container can reach.

      - `packages: BetaPackages`

        Package manager configuration.

        - `type: optional "packages"`

          Package configuration type

          default: packages

        - `apt: array of string`

          Ubuntu/Debian packages to install

        - `cargo: array of string`

          Rust packages to install

        - `gem: array of string`

          Ruby packages to install

        - `go: array of string`

          Go packages to install

        - `npm: array of string`

          Node.js packages to install

        - `pip: array of string`

          Python packages to install

    - `BetaSelfHostedConfig object`

      Configuration for self-hosted environments.

      - `type: "self_hosted"`

        Environment type

  - `created_at: string`

    RFC 3339 timestamp when environment was created

  - `description: string or null`

    User-provided description for the environment; null when unset

  - `metadata: map[string]`

    User-provided metadata key-value pairs

  - `name: string`

    Human-readable name for the environment

  - `updated_at: string`

    RFC 3339 timestamp when environment was last updated

  - `scope: optional "organization" or "account"`

    The visibility scope for this environment. 'organization' means visible to all accounts. 'account' means visible only to the owning account.

    - `"organization"`

    - `"account"`

- `next_page: string or null`

  Token for fetching the next page of results. If `null`, there are no more results available. Pass this value to the `page` parameter in the next request.

## Errors

Any method can also return the general [HTTP errors](https://platform.claude.com/docs/en/api/errors?sdk=http).

Each code below is the value of `error.details.error_code` in the response body.

- `claude_code_key_creator_not_member` (HTTP status 400)

  The API key belongs to the Claude Code workspace, and the user who created it is no longer a member of the organization or of that workspace.

- `organization_on_hold` (HTTP status 400)

  Anthropic has disabled the organization for trust and safety reasons. An organization disabled for any other reason, such as billing, does not get this code. `appeal_url`, when present, is where the organization can appeal.

## Example

```bash
curl https://api.anthropic.com/v1/environments \
    -H 'anthropic-version: 2026-10-21' \
    -H 'anthropic-beta: managed-agents-2026-04-01' \
    -H "Authorization: Bearer $ANTHROPIC_API_KEY"
```

### Response (200)

```json
{
  "data": [
    {
      "id": "env_011CZkZ9X2dpNyB7HsEFoRfW",
      "archived_at": null,
      "config": {
        "networking": {
          "allow_mcp_servers": false,
          "allow_package_managers": true,
          "allowed_hosts": [
            "api.example.com"
          ],
          "type": "limited"
        },
        "packages": {
          "apt": [],
          "cargo": [],
          "gem": [],
          "go": [],
          "npm": [],
          "pip": [
            "pandas",
            "numpy"
          ],
          "type": "packages"
        },
        "type": "cloud"
      },
      "created_at": "2026-03-15T10:00:00Z",
      "description": "Python environment with data-analysis packages.",
      "metadata": {},
      "name": "python-data-analysis",
      "type": "environment",
      "updated_at": "2026-03-15T10:00:00Z",
      "scope": "organization"
    }
  ],
  "next_page": "page_MjAyNS0wNS0xNFQwMDowMDowMFo="
}
```

## Example (Claude Platform on AWS)

```bash
curl https://aws-external-anthropic.$AWS_REGION.api.aws/v1/environments \
    -H 'anthropic-version: 2026-10-21' \
    -H 'anthropic-beta: managed-agents-2026-04-01' \
    --aws-sigv4 "aws:amz:$AWS_REGION:aws-external-anthropic" \
    --user "$AWS_ACCESS_KEY_ID:$AWS_SECRET_ACCESS_KEY" \
    -H "x-amz-security-token: $AWS_SESSION_TOKEN" \
    -H "anthropic-workspace-id: $ANTHROPIC_AWS_WORKSPACE_ID"
```

## Example (Google Cloud, Anthropic managed)

```bash
curl https://claude.googleapis.com/v1/projects/$ANTHROPIC_GOOGLE_CLOUD_PROJECT/locations/global/workspaces/$ANTHROPIC_GOOGLE_CLOUD_WORKSPACE_ID/invoke/v1/environments \
    -H 'anthropic-version: 2026-10-21' \
    -H 'anthropic-beta: managed-agents-2026-04-01' \
    -H "Authorization: Bearer $(gcloud auth application-default print-access-token)"
```