---
title: List Events (Amazon Bedrock)
url: https://platform.claude.com/docs/en/api/beta/bedrock/sessions/events/list
---

# List Events (Amazon Bedrock)

**GET** `/anthropic/v1/sessions/{session_id}/events`

Lists the session's events. The result of a built-in tool call can be a `user.tool_result` event or an `agent.tool_result` event, so handle both.

## Path parameters

- `session_id: string`

  Session ID to list events for.

## Query parameters

- `"created_at[gt]": optional string`

  Return events created after this time (exclusive). Compared against the event's `processed_at` value.

  format: date-time

- `"created_at[gte]": optional string`

  Return events created at or after this time (inclusive). Compared against the event's `processed_at` value.

  format: date-time

- `"created_at[lt]": optional string`

  Return events created before this time (exclusive). Compared against the event's `processed_at` value.

  format: date-time

- `"created_at[lte]": optional string`

  Return events created at or before this time (inclusive). Compared against the event's `processed_at` value.

  format: date-time

- `limit: optional number`

  Maximum results per page. Default 1000, maximum 1000.

  format: int32, maximum: 1000

- `order: optional "asc" or "desc"`

  Sort direction for results, ordered by the event's `processed_at`. Defaults to `asc` (chronological).

  - `"asc"`

  - `"desc"`

- `page: optional string`

  Opaque pagination cursor from a previous response's `next_page`.

- `"types[]": optional array of BetaManagedAgentsBedrockSessionEventType`

  Filter by event type. Values match the `type` field on returned events (for example, `user.message` or `agent.tool_use`). Omit to return all event types. If the service does not support MCP elicitation, a request that names `agent.mcp_elicitation` or `user.mcp_elicitation_response` fails with a 400 error. Send the request again without those types.

  - `"user.message"`

  - `"user.interrupt"`

  - `"user.tool_confirmation"`

  - `"user.custom_tool_result"`

  - `"user.define_outcome"`

  - `"user.tool_result"`

  - `"system.message"`

  - `"agent.custom_tool_use"`

  - `"agent.message"`

  - `"agent.thinking"`

  - `"agent.mcp_tool_use"`

  - `"agent.mcp_tool_result"`

  - `"agent.tool_use"`

  - `"agent.tool_result"`

  - `"agent.thread_message_received"`

  - `"agent.thread_message_sent"`

  - `"agent.thread_context_compacted"`

  - `"session.error"`

  - `"session.status_rescheduled"`

  - `"session.status_running"`

  - `"session.status_idle"`

  - `"session.status_terminated"`

  - `"session.thread_created"`

  - `"session.thread_status_running"`

  - `"session.thread_status_idle"`

  - `"session.thread_status_terminated"`

  - `"session.thread_status_rescheduled"`

  - `"session.updated"`

  - `"session.usage"`

  - `"agent.mcp_elicitation"`

  - `"user.mcp_elicitation_response"`

  - `"span.model_request_start"`

  - `"span.model_request_end"`

  - `"span.outcome_evaluation_start"`

  - `"span.outcome_evaluation_ongoing"`

  - `"span.outcome_evaluation_end"`

## Headers

- `"anthropic-version": optional string`

  The version of the Claude API you want to use.

  Read more about versioning and our version history [here](https://platform.claude.com/docs/en/api/versioning?sdk=http).

- `"anthropic-beta": optional array of AnthropicBeta`

  This endpoint is in beta: requests must send `managed-agents-2026-04-01` in this header.

  - `string`

  - `"computer-use-2024-10-22"`

  - `"computer-use-2025-01-24"`

  - `"output-128k-2025-02-19"`

  - `"mcp-client-2025-04-04"`

  - `"mcp-client-2025-11-20"`

  - `"dev-full-thinking-2025-05-14"`

  - `"interleaved-thinking-2025-05-14"`

  - `"code-execution-2025-05-22"`

  - `"context-1m-2025-08-07"`

  - `"context-management-2025-06-27"`

  - `"model-context-window-exceeded-2025-08-26"`

  - `"fast-mode-2026-02-01"`

  - `"output-300k-2026-03-24"`

  - `"user-profiles-2026-03-24"`

  - `"user-profiles-2026-08-18"`

  - `"user-profiles-2026-09-04"`

  - `"advisor-tool-2026-03-01"`

  - `"managed-agents-2026-04-01"`

  - `"dreaming-2026-04-21"`

  - `"thinking-token-count-2026-05-13"`

  - `"server-side-fallback-2026-06-01"`

  - `"server-side-fallback-2026-07-01"`

  - `"fallback-credit-2026-06-01"`

  - `"fallback-credit-2026-07-01"`

  - `"agent-memory-2026-07-22"`

  - `"mid-conversation-tool-changes-2026-07-01"`

  - `"compact-2026-01-12"`

  - `"computer-use-2025-11-24"`

  - `"mcp-tunnels-2026-06-22"`

  - `"structured-outputs-2025-11-13"`

  - `"task-budgets-2026-03-13"`

  - `"thinking-display-updates-2026-08-18"`

  - `"mid-conversation-output-config-2026-07-01"`

  - `"thinking-binding-controls-2026-08-01"`

  - `"mid-conversation-system-clear-at-2026-08-21"`

  - `"compact-2026-09-04"`

  - `"inline-tools-2026-09-15"`

  - `"mcp-client-2026-09-15"`

  - `"ce-plugins-2026-09-01"`

  - `"spend-limit-reads-2026-09-26"`

  - `"telemetry-destinations-2026-08-11"`

  - `"webhooks-2026-10-07"`

  - `"admin-user-sign-out-2026-10-08"`

  - `"message-threads-2026-08-12"`

  - `"analytics-usage-cost-2026-08-24"`

  - `"experimental-claude-tag-2026-10-21"`

  - `"admin-ip-allowlist-2026-10-22"`

  - `"ce-claude-code-managed-settings-2026-10-06"`

  - `"ce-connectors-2026-09-16"`

  - `"ce-project-tags-2026-10-09"`

  - `"efs-2026-10-01"`

  - `"google-managed-data-controls-2026-09-01"`

  - `"mcp-client-2026-11-21"`

  - `"platform-efs-attestation-2026-11-05"`

  - `"resumption-2026-10-08"`

  - `"thinking-display-titles-2026-12-01"`

  - `"user-profiles-billing-2026-10-01"`

## Returns

- `data: array of BetaManagedAgentsBedrockSessionEvent`

  Events for the session, ordered by `processed_at`.

  - `BetaManagedAgentsBedrockUserMessageEvent object`

    A user message event in the session conversation.

    - `type: "user.message"`

    - `id: string`

      Unique identifier for this event.

      pattern: ^sevt_(local_)?01[1-9A-HJ-NP-Za-km-z]{22}$

    - `content: array of BetaManagedAgentsTextBlock or BetaManagedAgentsImageBlock or BetaManagedAgentsDocumentBlock or BetaManagedAgentsRedactedBlock`

      Array of content blocks comprising the user message.

      - `BetaManagedAgentsTextBlock object`

        Regular text content.

        - `type: "text"`

        - `text: string`

          The text content.

          minLength: 1

      - `BetaManagedAgentsImageBlock object`

        Image content specified directly as base64 data or as a reference via a URL.

        - `type: "image"`

        - `source: BetaManagedAgentsBase64ImageSource or BetaManagedAgentsURLImageSource or BetaManagedAgentsFileImageSource`

          The source of the image data.

          - `BetaManagedAgentsBase64ImageSource object`

            Base64-encoded image data.

            - `type: "base64"`

            - `data: string`

              Base64-encoded image data.

              minLength: 1

            - `media_type: string`

              MIME type of the image (e.g., "image/png", "image/jpeg", "image/gif", "image/webp").

              minLength: 1

          - `BetaManagedAgentsURLImageSource object`

            Image referenced by URL.

            - `type: "url"`

            - `url: string`

              URL of the image to fetch.

              minLength: 1

          - `BetaManagedAgentsFileImageSource object`

            Image referenced by file ID.

            - `type: "file"`

            - `file_id: string`

              ID of a previously uploaded file.

              minLength: 1

      - `BetaManagedAgentsDocumentBlock object`

        Document content, either specified directly as base64 data, as text, or as a reference via a URL.

        - `type: "document"`

        - `source: BetaManagedAgentsBase64DocumentSource or BetaManagedAgentsPlainTextDocumentSource or BetaManagedAgentsURLDocumentSource or BetaManagedAgentsFileDocumentSource`

          The source of the document data.

          - `BetaManagedAgentsBase64DocumentSource object`

            Base64-encoded document data.

            - `type: "base64"`

            - `data: string`

              Base64-encoded document data.

              minLength: 1

            - `media_type: string`

              MIME type of the document (e.g., "application/pdf").

              minLength: 1

          - `BetaManagedAgentsPlainTextDocumentSource object`

            Plain text document content.

            - `type: "text"`

            - `data: string`

              The plain text content.

              minLength: 1

            - `media_type: "text/plain"`

              MIME type of the text content. Must be "text/plain".

          - `BetaManagedAgentsURLDocumentSource object`

            Document referenced by URL.

            - `type: "url"`

            - `url: string`

              URL of the document to fetch.

              minLength: 1

          - `BetaManagedAgentsFileDocumentSource object`

            Document referenced by file ID.

            - `type: "file"`

            - `file_id: string`

              ID of a previously uploaded file.

              minLength: 1

        - `context: optional string or null`

          Additional context about the document for the model.

        - `title: optional string or null`

          The title of the document.

      - `BetaManagedAgentsRedactedBlock object`

        Placeholder for content withheld by Anthropic model policy.

        - `type: "redacted"`

    - `sent_by: BetaManagedAgentsCallerIdentity or null`

      The caller that sent this event. Null when no sender was recorded.

      - `BetaManagedAgentsPersonActor object`

        A person who signed in through an identity provider.

        - `type: "person_actor"`

        - `issuer: string`

          The person's identity provider.

          maxLength: 512

        - `subject: string`

          The person's subject at that identity provider.

          maxLength: 1024

      - `BetaManagedAgentsRoleActor object`

        An IAM role.

        - `type: "role_actor"`

        - `arn: string`

          The IAM role's ARN.

          maxLength: 768

        - `role_id: string`

          The IAM role's unique ID.

          maxLength: 128

      - `BetaManagedAgentsIAMUserActor object`

        An IAM user.

        - `type: "iam_user_actor"`

        - `arn: string`

          The IAM user's ARN at the time of the request. Renaming the user changes its ARN and not its ID.

          maxLength: 768

        - `iam_user_id: string`

          The IAM user's unique ID.

          maxLength: 128

      - `BetaManagedAgentsRootUserActor object`

        The root user of an AWS account.

        - `type: "root_user_actor"`

        - `arn: string`

          The root user's ARN.

          maxLength: 768

    - `processed_at: optional string`

      Timestamp when the agent finished processing this message. Omitted while the event is queued.

      format: date-time

  - `BetaManagedAgentsBedrockUserInterruptEvent object`

    An interrupt event that pauses agent execution and returns control to the user.

    - `type: "user.interrupt"`

    - `id: string`

      Unique identifier for this event.

      pattern: ^sevt_(local_)?01[1-9A-HJ-NP-Za-km-z]{22}$

    - `sent_by: BetaManagedAgentsCallerIdentity or null`

      The caller that sent this event. Null when no sender was recorded.

    - `processed_at: optional string`

      Timestamp when the interrupt was processed. Omitted while the event is queued.

      format: date-time

    - `session_thread_id: optional string`

      If absent, interrupts every non-archived thread in a multiagent session (or the primary alone in a single-agent session). If present, interrupts only the named thread.

      pattern: ^sthr_(local_)?01[1-9A-HJ-NP-Za-km-z]{22}$

  - `BetaManagedAgentsBedrockUserToolConfirmationEvent object`

    A tool confirmation event that approves or denies a pending tool execution.

    - `type: "user.tool_confirmation"`

    - `id: string`

      Unique identifier for this event.

      pattern: ^sevt_(local_)?01[1-9A-HJ-NP-Za-km-z]{22}$

    - `result: "allow" or "deny"`

      The confirmation result: 'allow' or 'deny'.

      - `"allow"`

      - `"deny"`

    - `sent_by: BetaManagedAgentsCallerIdentity or null`

      The caller that sent this event. Null when no sender was recorded.

    - `tool_use_id: string`

      The id of the `agent.tool_use`, `agent.mcp_tool_use` or `agent.custom_tool_use` event this confirmation answers. That event has `evaluated_permission` `ask`. A `session.status_idle` event's `stop_reason.event_ids` field can also list the id, but that event can come much later, or never.

      pattern: ^(sevt_|toolu_)[A-Za-z0-9_-]+$

    - `deny_message: optional string`

      Message providing context for a 'deny' decision.

    - `processed_at: optional string`

      Timestamp when the confirmation was processed. Omitted while the event is queued.

      format: date-time

    - `session_thread_id: optional string`

      Set by the server to the subagent thread this confirmation was routed to. Omitted when it was routed to the primary thread.

      pattern: ^sthr_(local_)?01[1-9A-HJ-NP-Za-km-z]{22}$

  - `BetaManagedAgentsBedrockUserCustomToolResultEvent object`

    Event sent by the client providing the result of a custom tool execution.

    - `type: "user.custom_tool_result"`

    - `id: string`

      Unique identifier for this event.

      pattern: ^sevt_(local_)?01[1-9A-HJ-NP-Za-km-z]{22}$

    - `custom_tool_use_id: string`

      The id of the `agent.custom_tool_use` event this result corresponds to. A `session.status_idle` event's `stop_reason.event_ids` field can also list the id, but that event can come much later, or never.

    - `sent_by: BetaManagedAgentsCallerIdentity or null`

      The caller that sent this event. Null when no sender was recorded.

    - `content: optional array of BetaManagedAgentsTextBlock or BetaManagedAgentsImageBlock or BetaManagedAgentsDocumentBlock or BetaManagedAgentsSearchResultBlock`

      The result content returned by the tool.

      - `BetaManagedAgentsTextBlock object`

        Regular text content.

      - `BetaManagedAgentsImageBlock object`

        Image content specified directly as base64 data or as a reference via a URL.

      - `BetaManagedAgentsDocumentBlock object`

        Document content, either specified directly as base64 data, as text, or as a reference via a URL.

      - `BetaManagedAgentsSearchResultBlock object`

        A block containing a web search result.

        - `type: "search_result"`

        - `citations: BetaManagedAgentsSearchResultCitations`

          Citation settings for this search result.

          - `enabled: boolean`

            Whether citations are enabled for this search result.

        - `content: array of BetaManagedAgentsSearchResultContent`

          Array of text content blocks from the search result.

          - `type: "text"`

          - `text: string`

            The text content.

            minLength: 1

        - `source: string`

          The URL source of the search result.

          minLength: 1

        - `title: string`

          The title of the search result.

          minLength: 1

    - `is_error: optional boolean`

      Whether the tool execution resulted in an error.

    - `processed_at: optional string`

      Timestamp when this result was processed. Omitted while the event is queued.

      format: date-time

    - `session_thread_id: optional string`

      Set by the server to the subagent thread this result was routed to. Omitted when it was routed to the primary thread.

      pattern: ^sthr_(local_)?01[1-9A-HJ-NP-Za-km-z]{22}$

  - `BetaManagedAgentsBedrockUserDefineOutcomeEvent object`

    A stored `user.define_outcome` event. It holds the server-generated `outcome_id` that the `span.outcome_evaluation_*` events reference. Amazon Bedrock does not support outcomes: a request that sends this event fails with a 400 error. When the error has details, `error.details.error_code` is `feature_unsupported_on_platform`.

    - `type: "user.define_outcome"`

    - `id: string`

      Unique identifier for this event.

      pattern: ^sevt_(local_)?01[1-9A-HJ-NP-Za-km-z]{22}$

    - `description: string`

      What the agent should produce. Copied from the input event.

    - `max_iterations: number or null`

      Evaluate-then-revise cycles before giving up. Null when the input event set none.

      format: int32

    - `outcome_id: string`

      Server-generated `outc_` ID for this outcome. Referenced by `span.outcome_evaluation_*` events and the session's `outcome_evaluations` list.

      pattern: ^outc_(local_)?01[1-9A-HJ-NP-Za-km-z]{22}$

    - `processed_at: string`

      The arrival time while the outcome waits, then the time the server processed the event.

      format: date-time

    - `rubric: BetaManagedAgentsFileRubric or BetaManagedAgentsTextRubric`

      How to grade the outcome.

      - `BetaManagedAgentsFileRubric object`

        Rubric referenced by a file uploaded via the Files API.

        - `type: "file"`

        - `file_id: string`

          ID of the rubric file.

      - `BetaManagedAgentsTextRubric object`

        Rubric content provided inline as text.

        - `type: "text"`

        - `content: string`

          Rubric content. Plain text or markdown — the grader treats it as freeform text.

    - `sent_by: BetaManagedAgentsCallerIdentity or null`

      The caller that sent this event. Null when no sender was recorded.

  - `BetaManagedAgentsUserToolResultEvent object`

    Event sent by the client providing the result of an agent-toolset tool execution. Only valid on `self_hosted` environments, where sandbox-routed tools are executed by the client rather than the server.

    - `type: "user.tool_result"`

    - `id: string`

      Unique identifier for this event.

    - `tool_use_id: string`

      The id of the `agent.tool_use` event this result corresponds to, which can be found in the last `session.status_idle` [event's](https://platform.claude.com/docs/en/api/beta/sessions/events/list?sdk=http#beta_managed_agents_session_requires_action.event_ids) `stop_reason.event_ids` field. If the session has `async_tools` enabled, the session may never enter the idle state, so watch for `agent.tool_use` events and not session status. Run a call only if its `evaluated_permission` is `allow`, or after a `user.tool_confirmation` allows it.

    - `content: optional array of BetaManagedAgentsTextBlock or BetaManagedAgentsImageBlock or BetaManagedAgentsDocumentBlock or BetaManagedAgentsSearchResultBlock`

      The result content returned by the tool.

      - `BetaManagedAgentsTextBlock object`

        Regular text content.

      - `BetaManagedAgentsImageBlock object`

        Image content specified directly as base64 data or as a reference via a URL.

      - `BetaManagedAgentsDocumentBlock object`

        Document content, either specified directly as base64 data, as text, or as a reference via a URL.

      - `BetaManagedAgentsSearchResultBlock object`

        A block containing a web search result.

    - `is_error: optional boolean or null`

      Whether the tool execution resulted in an error.

    - `processed_at: optional string or null`

      Timestamp when this result was processed.

      format: date-time

    - `session_thread_id: optional string or null`

      Set by the server to the subagent thread this result was routed to. Omitted when it was routed to the primary thread.

  - `BetaManagedAgentsBedrockSystemMessageEvent object`

    A mid-conversation system message event. Carries system-role content that is appended to the session as a `role: "system"` turn.

    - `type: "system.message"`

    - `id: string`

      Unique identifier for this event.

      pattern: ^sevt_(local_)?01[1-9A-HJ-NP-Za-km-z]{22}$

    - `content: array of BetaManagedAgentsSystemContentBlock`

      System content blocks. Text-only.

      - `type: "text"`

      - `text: string`

        The text content.

        minLength: 1

    - `sent_by: BetaManagedAgentsCallerIdentity or null`

      The caller that sent this event. Null when no sender was recorded.

    - `processed_at: optional string`

      Timestamp when this system message was processed. Omitted while the event is queued.

      format: date-time

  - `BetaManagedAgentsAgentCustomToolUseEvent object`

    Event emitted when the agent calls a custom tool. When `evaluated_permission` is present, act on it as soon as this event arrives, without waiting for `session.status_idle`: on `allow`, run the tool and send `user.custom_tool_result`; on `ask`, send `user.tool_confirmation`; on `deny`, do not run the tool. The session stays `running` while it has other work to do, so an idle event for this call can come much later, or never. When `evaluated_permission` is absent, no decision is shown and the server may have refused the call: run it only once a `session.status_idle` lists its id in `stop_reason.event_ids`, even if that takes a long time or never happens. In either case, the server can close a call before the client answers it, for example at an interrupt: a result for this event's id that the client did not send then appears on the thread that made the call. The call is then over: do not start the tool, stop it if it is running, and send nothing more for this id.

    - `type: "agent.custom_tool_use"`

    - `id: string`

      Unique identifier for this event.

    - `input: map[unknown]`

      Input parameters for the tool call.

    - `name: string`

      Name of the custom tool being called.

    - `processed_at: string`

      Timestamp when this tool use was processed.

      format: date-time

    - `evaluated_permission: optional BetaManagedAgentsAgentEvaluatedPermission`

      The server's permission decision for this call. allow: the call waits for the client to run the tool and send `user.custom_tool_result`. ask: the call waits for a `user.tool_confirmation` naming this event's id; if the client allows the call, it then runs the tool and sends `user.custom_tool_result` for the same id, and no new `agent.custom_tool_use` event comes for it. deny: the call is not for the client to run; the server closes it with an error result itself, and any result the client sends for this id has no effect. Can be absent, for example on events recorded before custom tools carried a permission policy. An absent value is not a decision, and the server may have refused the call: run such a call only once a `session.status_idle` lists its id in `stop_reason.event_ids`. If `evaluated_permission` is present, do not wait for an idle event.

      - `"allow"`

      - `"ask"`

      - `"deny"`

    - `evaluation: optional BetaManagedAgentsAgentToolEvaluation`

      Which resolved permission_policy produced evaluated_permission: always_allow, always_ask, or auto (with the server's per-invocation judgement). Absent when evaluated_permission is absent, and when the server refused the call before any policy applied (for example, the tool was removed from the session); such a refusal has evaluated_permission deny.

      - `BetaManagedAgentsAgentToolEvaluationAlwaysAllow object`

        The resolved permission_policy was always_allow; accompanies evaluated_permission "allow".

        - `type: "always_allow"`

      - `BetaManagedAgentsAgentToolEvaluationAlwaysAsk object`

        The resolved permission_policy was always_ask; accompanies evaluated_permission "ask".

        - `type: "always_ask"`

      - `BetaManagedAgentsAgentToolEvaluationAuto object`

        The resolved permission_policy was auto: the server judged this invocation individually.

        - `type: "auto"`

        - `evaluated_permission: BetaManagedAgentsAgentAutoEvaluatedPermission`

          The server's judgement for this invocation.

          - `BetaManagedAgentsAgentAutoEvaluatedPermissionAllow object`

            The server judged the invocation safe to execute without client approval.

            - `type: "allow"`

          - `BetaManagedAgentsAgentAutoEvaluatedPermissionAsk object`

            The server reached no judgement; the invocation is held for client approval.

            - `type: "ask"`

            - `reason_code: string`

              The judgement's grounds in registry-bound terms, for client branching and audit rather than end-user display. Open registry; currently "indeterminate" (no judgement was reached). Clients must tolerate values outside this set.

              maxLength: 64

          - `BetaManagedAgentsAgentAutoEvaluatedPermissionDeny object`

            The server judged the invocation high-risk, or reached no judgement and did not hold it for client approval (for example, because the organization is out of credits or has reached a spend limit): it is not executed, and an error tool result is appended in its place.

            - `type: "deny"`

            - `reason_code: string`

              The judgement's grounds in registry-bound terms. Open registry; currently "high_risk" (judged high-risk; the call does not run) and "indeterminate" (no judgement was reached; the call does not run). Clients must tolerate values outside this set.

              maxLength: 64

    - `session_thread_id: optional string or null`

      When set, this event was cross-posted from a subagent's thread to surface its custom tool use on the primary thread's stream. Empty on the thread's own events. Informational only: the server routes the matching `user.custom_tool_result` by `custom_tool_use_id`, so clients do not send it back.

  - `BetaManagedAgentsAgentMessageEvent object`

    An agent response event in the session conversation.

    - `type: "agent.message"`

    - `id: string`

      Unique identifier for this event.

    - `content: array of BetaManagedAgentsTextBlock or BetaManagedAgentsRedactedBlock`

      Array of text blocks comprising the agent response.

      - `BetaManagedAgentsTextBlock object`

        Regular text content.

      - `BetaManagedAgentsRedactedBlock object`

        Placeholder for content withheld by Anthropic model policy.

    - `processed_at: string`

      Timestamp when this response was generated.

      format: date-time

  - `BetaManagedAgentsAgentThinkingEvent object`

    Indicates the agent is making forward progress via extended thinking. A progress signal, not a content carrier.

    - `type: "agent.thinking"`

    - `id: string`

      Unique identifier for this event.

    - `processed_at: string`

      Timestamp when this thinking was produced.

      format: date-time

  - `BetaManagedAgentsAgentMCPToolUseEvent object`

    Event emitted when the agent invokes a tool provided by an MCP server.

    - `type: "agent.mcp_tool_use"`

    - `id: string`

      Unique identifier for this event.

    - `input: map[unknown]`

      Input parameters for the tool call.

    - `mcp_server_name: string`

      Name of the MCP server providing the tool.

    - `name: string`

      Name of the MCP tool being used.

    - `processed_at: string`

      Timestamp when this event was processed.

      format: date-time

    - `evaluated_permission: optional BetaManagedAgentsAgentEvaluatedPermission`

      The evaluated permission policy for this tool invocation.

    - `evaluation: optional BetaManagedAgentsAgentToolEvaluation`

      Which resolved permission_policy produced evaluated_permission: always_allow, always_ask, or auto (with the server's per-invocation judgement). Absent only when the server refused the call before any policy applied (for example, the named tool is not enabled in the session); such a refusal has evaluated_permission deny. An event recorded before this field existed reads as the arm its evaluated_permission implies (always_allow for allow, always_ask for ask).

    - `session_thread_id: optional string or null`

      When set, this event was cross-posted from a subagent's thread to surface its permission request on the primary thread's stream. Empty on the thread's own events. Informational only: the server routes the matching `user.tool_confirmation` by `tool_use_id`, so clients do not send it back.

  - `BetaManagedAgentsBedrockAgentMCPToolResultEvent object`

    Event representing the result of an MCP tool execution.

    - `type: "agent.mcp_tool_result"`

    - `id: string`

      Unique identifier for this event.

      pattern: ^sevt_(local_)?01[1-9A-HJ-NP-Za-km-z]{22}$

    - `content: array of BetaManagedAgentsTextBlock or BetaManagedAgentsImageBlock or BetaManagedAgentsDocumentBlock or BetaManagedAgentsSearchResultBlock`

      The result content returned by the tool.

      - `BetaManagedAgentsTextBlock object`

        Regular text content.

      - `BetaManagedAgentsImageBlock object`

        Image content specified directly as base64 data or as a reference via a URL.

      - `BetaManagedAgentsDocumentBlock object`

        Document content, either specified directly as base64 data, as text, or as a reference via a URL.

      - `BetaManagedAgentsSearchResultBlock object`

        A block containing a web search result.

    - `is_error: boolean`

      Whether the tool execution resulted in an error.

    - `mcp_tool_use_id: string`

      The id of the `agent.mcp_tool_use` event this result corresponds to.

      pattern: ^sevt_(local_)?01[1-9A-HJ-NP-Za-km-z]{22}$

    - `processed_at: string or null`

      Timestamp when this event was processed. Null while the result is queued.

      format: date-time

  - `BetaManagedAgentsAgentToolUseEvent object`

    Event emitted when the agent invokes a built-in agent tool.

    - `type: "agent.tool_use"`

    - `id: string`

      Unique identifier for this event.

    - `input: map[unknown]`

      Input parameters for the tool call.

    - `name: string`

      Name of the agent tool being used.

    - `processed_at: string`

      Timestamp when this event was processed.

      format: date-time

    - `evaluated_permission: optional BetaManagedAgentsAgentEvaluatedPermission`

      The evaluated permission policy for this tool invocation.

    - `evaluation: optional BetaManagedAgentsAgentToolEvaluation`

      Which resolved permission_policy produced evaluated_permission: always_allow, always_ask, or auto (with the server's per-invocation judgement). Absent only when the server refused the call before any policy applied (for example, the named tool is not enabled in the session); such a refusal has evaluated_permission deny. An event recorded before this field existed reads as the arm its evaluated_permission implies (always_allow for allow, always_ask for ask).

    - `session_thread_id: optional string or null`

      When set, this event was cross-posted from a subagent's thread to surface its permission request on the primary thread's stream. Empty on the thread's own events. Informational only: the server routes the matching `user.tool_confirmation` or `user.tool_result` by `tool_use_id`, so clients do not send it back.

  - `BetaManagedAgentsBedrockAgentToolResultEvent object`

    The result of a tool call that the service ran or ended itself, such as a memory tool call, or a built-in tool call that was interrupted or denied. A call that goes to the sandbox normally gets a `user.tool_result` event instead, even when the sandbox does not start or stops answering. Clients cannot send either event.

    - `type: "agent.tool_result"`

    - `id: string`

      Unique identifier for this event.

      pattern: ^sevt_(local_)?01[1-9A-HJ-NP-Za-km-z]{22}$

    - `content: array of BetaManagedAgentsTextBlock or BetaManagedAgentsImageBlock or BetaManagedAgentsDocumentBlock or BetaManagedAgentsSearchResultBlock`

      The result content returned by the tool.

      - `BetaManagedAgentsTextBlock object`

        Regular text content.

      - `BetaManagedAgentsImageBlock object`

        Image content specified directly as base64 data or as a reference via a URL.

      - `BetaManagedAgentsDocumentBlock object`

        Document content, either specified directly as base64 data, as text, or as a reference via a URL.

      - `BetaManagedAgentsSearchResultBlock object`

        A block containing a web search result.

    - `is_error: boolean`

      Whether the tool execution resulted in an error.

    - `processed_at: string or null`

      Timestamp when this event was processed. Null while the result is queued.

      format: date-time

    - `tool_use_id: string`

      The id of the `agent.tool_use` event this result corresponds to.

      pattern: ^sevt_(local_)?01[1-9A-HJ-NP-Za-km-z]{22}$

  - `BetaManagedAgentsAgentThreadMessageReceivedEvent object`

    Delivery event written to the target thread's input stream when an agent-to-agent message arrives.

    - `type: "agent.thread_message_received"`

    - `id: string`

      Unique identifier for this event.

    - `content: array of BetaManagedAgentsTextBlock or BetaManagedAgentsImageBlock or BetaManagedAgentsDocumentBlock or BetaManagedAgentsRedactedBlock`

      Message content blocks.

      - `BetaManagedAgentsTextBlock object`

        Regular text content.

      - `BetaManagedAgentsImageBlock object`

        Image content specified directly as base64 data or as a reference via a URL.

      - `BetaManagedAgentsDocumentBlock object`

        Document content, either specified directly as base64 data, as text, or as a reference via a URL.

      - `BetaManagedAgentsRedactedBlock object`

        Placeholder for content withheld by Anthropic model policy.

    - `from_session_thread_id: string`

      Public `sthr_` ID of the thread that sent the message.

    - `processed_at: string`

      Timestamp when the message was received.

      format: date-time

    - `from_agent_name: optional string or null`

      Name of the callable agent this message came from. Absent when received from the primary agent.

  - `BetaManagedAgentsAgentThreadMessageSentEvent object`

    Observability event emitted to the sender's output stream when an agent-to-agent message is sent.

    - `type: "agent.thread_message_sent"`

    - `id: string`

      Unique identifier for this event.

    - `content: array of BetaManagedAgentsTextBlock or BetaManagedAgentsImageBlock or BetaManagedAgentsDocumentBlock or BetaManagedAgentsRedactedBlock`

      Message content blocks.

      - `BetaManagedAgentsTextBlock object`

        Regular text content.

      - `BetaManagedAgentsImageBlock object`

        Image content specified directly as base64 data or as a reference via a URL.

      - `BetaManagedAgentsDocumentBlock object`

        Document content, either specified directly as base64 data, as text, or as a reference via a URL.

      - `BetaManagedAgentsRedactedBlock object`

        Placeholder for content withheld by Anthropic model policy.

    - `processed_at: string`

      Timestamp when the message was sent.

      format: date-time

    - `to_session_thread_id: string`

      Public `sthr_` ID of the thread the message was sent to.

    - `to_agent_name: optional string or null`

      Name of the callable agent this message was sent to. Absent when sent to the primary agent.

  - `BetaManagedAgentsAgentThreadContextCompactedEvent object`

    Indicates that context compaction (summarization) occurred during the session.

    - `type: "agent.thread_context_compacted"`

    - `id: string`

      Unique identifier for this event.

    - `processed_at: string`

      Timestamp when compaction was processed.

      format: date-time

  - `BetaManagedAgentsBedrockSessionErrorEvent object`

    An error event indicating a problem occurred during session execution.

    - `type: "session.error"`

    - `id: string`

      Unique identifier for this event.

      pattern: ^sevt_(local_)?01[1-9A-HJ-NP-Za-km-z]{22}$

    - `error: BetaManagedAgentsUnknownErrorObject or BetaManagedAgentsModelOverloadedErrorObject or BetaManagedAgentsModelRateLimitedErrorObject or 11 more`

      - `BetaManagedAgentsUnknownErrorObject object`

        An unknown or unexpected error occurred during session execution. A fallback variant; clients that don't recognize a new error code can match on `retry_status` and `message` alone.

        - `type: "unknown_error"`

        - `message: string`

          Human-readable error description.

        - `retry_status: BetaManagedAgentsRetryStatusRetrying or BetaManagedAgentsRetryStatusExhausted or BetaManagedAgentsRetryStatusTerminal`

          What the client should do next.

          - `BetaManagedAgentsRetryStatusRetrying object`

            The server is retrying automatically. Client should wait; the same error type may fire again as retrying, then once as exhausted when the retry budget runs out.

            - `type: "retrying"`

          - `BetaManagedAgentsRetryStatusExhausted object`

            This turn is dead and the session returns to idle. Client may send a new prompt. User messages that the agent has not yet read stay queued for a later turn. If the session has `async_tools` enabled, it can stay `running` with no time limit. The client can send a new prompt before it goes idle, which can end open tool calls. It can also go idle with `requires_action` if a tool call still waits on the client.

            - `type: "exhausted"`

          - `BetaManagedAgentsRetryStatusTerminal object`

            The session encountered a terminal error and will transition to `terminated` state.

            - `type: "terminal"`

      - `BetaManagedAgentsModelOverloadedErrorObject object`

        The model is currently overloaded. Emitted after automatic retries are exhausted.

        - `type: "model_overloaded_error"`

        - `message: string`

          Human-readable error description.

        - `retry_status: BetaManagedAgentsRetryStatusRetrying or BetaManagedAgentsRetryStatusExhausted or BetaManagedAgentsRetryStatusTerminal`

          What the client should do next.

          - `BetaManagedAgentsRetryStatusRetrying object`

            The server is retrying automatically. Client should wait; the same error type may fire again as retrying, then once as exhausted when the retry budget runs out.

          - `BetaManagedAgentsRetryStatusExhausted object`

            This turn is dead and the session returns to idle. Client may send a new prompt. User messages that the agent has not yet read stay queued for a later turn. If the session has `async_tools` enabled, it can stay `running` with no time limit. The client can send a new prompt before it goes idle, which can end open tool calls. It can also go idle with `requires_action` if a tool call still waits on the client.

          - `BetaManagedAgentsRetryStatusTerminal object`

            The session encountered a terminal error and will transition to `terminated` state.

      - `BetaManagedAgentsModelRateLimitedErrorObject object`

        The model request was rate-limited.

        - `type: "model_rate_limited_error"`

        - `message: string`

          Human-readable error description.

        - `retry_status: BetaManagedAgentsRetryStatusRetrying or BetaManagedAgentsRetryStatusExhausted or BetaManagedAgentsRetryStatusTerminal`

          What the client should do next.

          - `BetaManagedAgentsRetryStatusRetrying object`

            The server is retrying automatically. Client should wait; the same error type may fire again as retrying, then once as exhausted when the retry budget runs out.

          - `BetaManagedAgentsRetryStatusExhausted object`

            This turn is dead and the session returns to idle. Client may send a new prompt. User messages that the agent has not yet read stay queued for a later turn. If the session has `async_tools` enabled, it can stay `running` with no time limit. The client can send a new prompt before it goes idle, which can end open tool calls. It can also go idle with `requires_action` if a tool call still waits on the client.

          - `BetaManagedAgentsRetryStatusTerminal object`

            The session encountered a terminal error and will transition to `terminated` state.

      - `BetaManagedAgentsModelRequestFailedErrorObject object`

        A model request failed for a reason other than overload or rate-limiting.

        - `type: "model_request_failed_error"`

        - `message: string`

          Human-readable error description.

        - `retry_status: BetaManagedAgentsRetryStatusRetrying or BetaManagedAgentsRetryStatusExhausted or BetaManagedAgentsRetryStatusTerminal`

          What the client should do next.

          - `BetaManagedAgentsRetryStatusRetrying object`

            The server is retrying automatically. Client should wait; the same error type may fire again as retrying, then once as exhausted when the retry budget runs out.

          - `BetaManagedAgentsRetryStatusExhausted object`

            This turn is dead and the session returns to idle. Client may send a new prompt. User messages that the agent has not yet read stay queued for a later turn. If the session has `async_tools` enabled, it can stay `running` with no time limit. The client can send a new prompt before it goes idle, which can end open tool calls. It can also go idle with `requires_action` if a tool call still waits on the client.

          - `BetaManagedAgentsRetryStatusTerminal object`

            The session encountered a terminal error and will transition to `terminated` state.

      - `BetaManagedAgentsMCPConnectionFailedErrorObject object`

        Failed to connect to an MCP server.

        - `type: "mcp_connection_failed_error"`

        - `mcp_server_name: string`

          Name of the MCP server that failed to connect.

        - `message: string`

          Human-readable error description.

        - `retry_status: BetaManagedAgentsRetryStatusRetrying or BetaManagedAgentsRetryStatusExhausted or BetaManagedAgentsRetryStatusTerminal`

          What the client should do next.

          - `BetaManagedAgentsRetryStatusRetrying object`

            The server is retrying automatically. Client should wait; the same error type may fire again as retrying, then once as exhausted when the retry budget runs out.

          - `BetaManagedAgentsRetryStatusExhausted object`

            This turn is dead and the session returns to idle. Client may send a new prompt. User messages that the agent has not yet read stay queued for a later turn. If the session has `async_tools` enabled, it can stay `running` with no time limit. The client can send a new prompt before it goes idle, which can end open tool calls. It can also go idle with `requires_action` if a tool call still waits on the client.

          - `BetaManagedAgentsRetryStatusTerminal object`

            The session encountered a terminal error and will transition to `terminated` state.

      - `BetaManagedAgentsMCPAuthenticationFailedErrorObject object`

        Authentication to an MCP server failed.

        - `type: "mcp_authentication_failed_error"`

        - `mcp_server_name: string`

          Name of the MCP server that failed authentication.

        - `message: string`

          Human-readable error description.

        - `retry_status: BetaManagedAgentsRetryStatusRetrying or BetaManagedAgentsRetryStatusExhausted or BetaManagedAgentsRetryStatusTerminal`

          What the client should do next.

          - `BetaManagedAgentsRetryStatusRetrying object`

            The server is retrying automatically. Client should wait; the same error type may fire again as retrying, then once as exhausted when the retry budget runs out.

          - `BetaManagedAgentsRetryStatusExhausted object`

            This turn is dead and the session returns to idle. Client may send a new prompt. User messages that the agent has not yet read stay queued for a later turn. If the session has `async_tools` enabled, it can stay `running` with no time limit. The client can send a new prompt before it goes idle, which can end open tool calls. It can also go idle with `requires_action` if a tool call still waits on the client.

          - `BetaManagedAgentsRetryStatusTerminal object`

            The session encountered a terminal error and will transition to `terminated` state.

      - `BetaManagedAgentsToolUseLimitReachedErrorObject object`

        The turn stopped at one of two limits on tool use, not because a request failed. One limit is on tool-use rounds (one model response that calls tools, plus running those tools, is one round). The other is on model responses in a row that each request a single tool call and are cut off by the model's output or context limit before the call is complete. None of those calls runs. `message` states the limit that applied. The thread goes idle with `stop_reason: retries_exhausted` (a child thread then terminates); the next `user.message` starts a new turn. If the session has `async_tools` enabled, the thread can stay `running` first. It can also go idle with `requires_action`, without terminating, if a tool call still waits on the client.

        - `type: "tool_use_limit_reached_error"`

        - `message: string`

          Human-readable error description.

        - `retry_status: BetaManagedAgentsRetryStatusRetrying or BetaManagedAgentsRetryStatusExhausted or BetaManagedAgentsRetryStatusTerminal`

          What the client should do next.

          - `BetaManagedAgentsRetryStatusRetrying object`

            The server is retrying automatically. Client should wait; the same error type may fire again as retrying, then once as exhausted when the retry budget runs out.

          - `BetaManagedAgentsRetryStatusExhausted object`

            This turn is dead and the session returns to idle. Client may send a new prompt. User messages that the agent has not yet read stay queued for a later turn. If the session has `async_tools` enabled, it can stay `running` with no time limit. The client can send a new prompt before it goes idle, which can end open tool calls. It can also go idle with `requires_action` if a tool call still waits on the client.

          - `BetaManagedAgentsRetryStatusTerminal object`

            The session encountered a terminal error and will transition to `terminated` state.

      - `BetaManagedAgentsCompactionLimitReachedErrorObject object`

        The turn stopped because the context was compacted the maximum number of times in a row without the model producing a message or a tool call, not because a request failed. The thread goes idle with `stop_reason: retries_exhausted` (a child thread then terminates); the next `user.message` starts a new turn. If the session has `async_tools` enabled, the thread can stay `running` first. It can also go idle with `requires_action`, without terminating, if a tool call still waits on the client.

        - `type: "compaction_limit_reached_error"`

        - `message: string`

          Human-readable error description.

        - `retry_status: BetaManagedAgentsRetryStatusRetrying or BetaManagedAgentsRetryStatusExhausted or BetaManagedAgentsRetryStatusTerminal`

          What the client should do next.

          - `BetaManagedAgentsRetryStatusRetrying object`

            The server is retrying automatically. Client should wait; the same error type may fire again as retrying, then once as exhausted when the retry budget runs out.

          - `BetaManagedAgentsRetryStatusExhausted object`

            This turn is dead and the session returns to idle. Client may send a new prompt. User messages that the agent has not yet read stay queued for a later turn. If the session has `async_tools` enabled, it can stay `running` with no time limit. The client can send a new prompt before it goes idle, which can end open tool calls. It can also go idle with `requires_action` if a tool call still waits on the client.

          - `BetaManagedAgentsRetryStatusTerminal object`

            The session encountered a terminal error and will transition to `terminated` state.

      - `BetaManagedAgentsS3AccessDeniedErrorObject object`

        S3 refused the sandbox's execution role, or the bucket does not belong to the account that created the session. No tool runs in the sandbox until it starts successfully.

        - `type: "s3_access_denied_error"`

        - `message: string`

          Human-readable error description.

        - `path: string or null`

          The `mount_path` of the entry that failed. Null when it could not be identified.

        - `retry_status: BetaManagedAgentsRetryStatusRetrying or BetaManagedAgentsRetryStatusExhausted or BetaManagedAgentsRetryStatusTerminal`

          What the client should do next. Always `exhausted`. Fix the cause before trying again. This error can end a running turn with the stop reason `retries_exhausted`. To retry, send a new message, which tries the mounts and copies again. Messages the session already accepted are kept, so do not send them again. If the session is already idle, it keeps its stop reason, and no `session.status_idle` event follows.

          - `BetaManagedAgentsRetryStatusRetrying object`

            The server is retrying automatically. Client should wait; the same error type may fire again as retrying, then once as exhausted when the retry budget runs out.

          - `BetaManagedAgentsRetryStatusExhausted object`

            This turn is dead and the session returns to idle. Client may send a new prompt. User messages that the agent has not yet read stay queued for a later turn. If the session has `async_tools` enabled, it can stay `running` with no time limit. The client can send a new prompt before it goes idle, which can end open tool calls. It can also go idle with `requires_action` if a tool call still waits on the client.

          - `BetaManagedAgentsRetryStatusTerminal object`

            The session encountered a terminal error and will transition to `terminated` state.

      - `BetaManagedAgentsS3NotFoundErrorObject object`

        The bucket of a mount, or the object of a copy, does not exist. No tool runs in the sandbox until it starts successfully.

        - `type: "s3_not_found_error"`

        - `message: string`

          Human-readable error description.

        - `path: string or null`

          The `mount_path` of the entry that failed. Null when it could not be identified.

        - `retry_status: BetaManagedAgentsRetryStatusRetrying or BetaManagedAgentsRetryStatusExhausted or BetaManagedAgentsRetryStatusTerminal`

          What the client should do next. Always `exhausted`. Fix the cause before trying again. This error can end a running turn with the stop reason `retries_exhausted`. To retry, send a new message, which tries the mounts and copies again. Messages the session already accepted are kept, so do not send them again. If the session is already idle, it keeps its stop reason, and no `session.status_idle` event follows.

          - `BetaManagedAgentsRetryStatusRetrying object`

            The server is retrying automatically. Client should wait; the same error type may fire again as retrying, then once as exhausted when the retry budget runs out.

          - `BetaManagedAgentsRetryStatusExhausted object`

            This turn is dead and the session returns to idle. Client may send a new prompt. User messages that the agent has not yet read stay queued for a later turn. If the session has `async_tools` enabled, it can stay `running` with no time limit. The client can send a new prompt before it goes idle, which can end open tool calls. It can also go idle with `requires_action` if a tool call still waits on the client.

          - `BetaManagedAgentsRetryStatusTerminal object`

            The session encountered a terminal error and will transition to `terminated` state.

      - `BetaManagedAgentsS3MountErrorObject object`

        A mount failed, and no more specific error type describes the cause. It can also be sent, with a null `path`, when the sandbox is not ready in time. No tool runs in the sandbox until it starts successfully.

        - `type: "s3_mount_error"`

        - `message: string`

          Human-readable error description.

        - `path: string or null`

          The `mount_path` of the entry that failed. Null when it could not be identified.

        - `retry_status: BetaManagedAgentsRetryStatusRetrying or BetaManagedAgentsRetryStatusExhausted or BetaManagedAgentsRetryStatusTerminal`

          What the client should do next. Always `exhausted`. Fix the cause, if there is one, before trying again. This error can end a running turn with the stop reason `retries_exhausted`. To retry, send a new message, which tries the mounts and copies again. Messages the session already accepted are kept, so do not send them again. If the session is already idle, it keeps its stop reason, and no `session.status_idle` event follows. If the sandbox stopped while a tool call was running and the retry fails too, create a new session.

          - `BetaManagedAgentsRetryStatusRetrying object`

            The server is retrying automatically. Client should wait; the same error type may fire again as retrying, then once as exhausted when the retry budget runs out.

          - `BetaManagedAgentsRetryStatusExhausted object`

            This turn is dead and the session returns to idle. Client may send a new prompt. User messages that the agent has not yet read stay queued for a later turn. If the session has `async_tools` enabled, it can stay `running` with no time limit. The client can send a new prompt before it goes idle, which can end open tool calls. It can also go idle with `requires_action` if a tool call still waits on the client.

          - `BetaManagedAgentsRetryStatusTerminal object`

            The session encountered a terminal error and will transition to `terminated` state.

      - `BetaManagedAgentsS3CopyErrorObject object`

        A copy failed, and no more specific error type describes the cause. An object over the `s3_object` size limits is one such cause. No tool runs in the sandbox until it starts successfully.

        - `type: "s3_copy_error"`

        - `message: string`

          Human-readable error description.

        - `path: string or null`

          The `mount_path` of the entry that failed. Null when it could not be identified.

        - `retry_status: BetaManagedAgentsRetryStatusRetrying or BetaManagedAgentsRetryStatusExhausted or BetaManagedAgentsRetryStatusTerminal`

          What the client should do next. Always `exhausted`. Fix the cause before trying again. This error can end a running turn with the stop reason `retries_exhausted`. To retry, send a new message, which tries the mounts and copies again. Messages the session already accepted are kept, so do not send them again. If the session is already idle, it keeps its stop reason, and no `session.status_idle` event follows.

          - `BetaManagedAgentsRetryStatusRetrying object`

            The server is retrying automatically. Client should wait; the same error type may fire again as retrying, then once as exhausted when the retry budget runs out.

          - `BetaManagedAgentsRetryStatusExhausted object`

            This turn is dead and the session returns to idle. Client may send a new prompt. User messages that the agent has not yet read stay queued for a later turn. If the session has `async_tools` enabled, it can stay `running` with no time limit. The client can send a new prompt before it goes idle, which can end open tool calls. It can also go idle with `requires_action` if a tool call still waits on the client.

          - `BetaManagedAgentsRetryStatusTerminal object`

            The session encountered a terminal error and will transition to `terminated` state.

      - `BetaManagedAgentsMountPathConflictErrorObject object`

        The `mount_path` of an `s3_mount` or `s3_object` is at, above, or under a mount the sandbox already holds. An `s3_object` under storage kept for this session alone, such as AgentCore session storage, is not a conflict. A retry cannot clear the conflict: create a new session with another path, or change the sandbox.

        - `type: "mount_path_conflict_error"`

        - `message: string`

          Human-readable error description.

        - `path: string or null`

          The `mount_path` of the entry that failed. Null when it could not be identified.

        - `retry_status: BetaManagedAgentsRetryStatusRetrying or BetaManagedAgentsRetryStatusExhausted or BetaManagedAgentsRetryStatusTerminal`

          What the client should do next. Always `exhausted`. Create a new session with another path, or change the sandbox. This error can end a running turn with the stop reason `retries_exhausted`. If the session is already idle, it keeps its stop reason, and no `session.status_idle` event follows.

          - `BetaManagedAgentsRetryStatusRetrying object`

            The server is retrying automatically. Client should wait; the same error type may fire again as retrying, then once as exhausted when the retry budget runs out.

          - `BetaManagedAgentsRetryStatusExhausted object`

            This turn is dead and the session returns to idle. Client may send a new prompt. User messages that the agent has not yet read stay queued for a later turn. If the session has `async_tools` enabled, it can stay `running` with no time limit. The client can send a new prompt before it goes idle, which can end open tool calls. It can also go idle with `requires_action` if a tool call still waits on the client.

          - `BetaManagedAgentsRetryStatusTerminal object`

            The session encountered a terminal error and will transition to `terminated` state.

      - `BetaManagedAgentsWorkingDirectoryErrorObject object`

        `working_directory` does not exist, and the user the session's tools run as may not create it. A retry cannot clear it: create a new session with another path, or change the sandbox.

        - `type: "working_directory_error"`

        - `message: string`

          Human-readable error description.

        - `path: string or null`

          The session's `working_directory`. Null when it could not be identified.

        - `retry_status: BetaManagedAgentsRetryStatusRetrying or BetaManagedAgentsRetryStatusExhausted or BetaManagedAgentsRetryStatusTerminal`

          What the client should do next. Always `exhausted`. Create a new session with another path, or change the sandbox. This error can end a running turn with the stop reason `retries_exhausted`. If the session is already idle, it keeps its stop reason, and no `session.status_idle` event follows.

          - `BetaManagedAgentsRetryStatusRetrying object`

            The server is retrying automatically. Client should wait; the same error type may fire again as retrying, then once as exhausted when the retry budget runs out.

          - `BetaManagedAgentsRetryStatusExhausted object`

            This turn is dead and the session returns to idle. Client may send a new prompt. User messages that the agent has not yet read stay queued for a later turn. If the session has `async_tools` enabled, it can stay `running` with no time limit. The client can send a new prompt before it goes idle, which can end open tool calls. It can also go idle with `requires_action` if a tool call still waits on the client.

          - `BetaManagedAgentsRetryStatusTerminal object`

            The session encountered a terminal error and will transition to `terminated` state.

    - `processed_at: string`

      Timestamp when the error occurred.

      format: date-time

  - `BetaManagedAgentsSessionStatusRescheduledEvent object`

    Indicates the session is recovering from an error state and is rescheduled for execution.

    - `type: "session.status_rescheduled"`

    - `id: string`

      Unique identifier for this event.

    - `processed_at: string`

      Timestamp of status change.

      format: date-time

  - `BetaManagedAgentsSessionStatusRunningEvent object`

    Indicates the session is actively running and the agent is working.

    - `type: "session.status_running"`

    - `id: string`

      Unique identifier for this event.

    - `processed_at: string`

      Timestamp of status change.

      format: date-time

  - `BetaManagedAgentsSessionStatusIdleEvent object`

    Indicates the agent has paused and is awaiting user input.

    - `type: "session.status_idle"`

    - `id: string`

      Unique identifier for this event.

    - `processed_at: string`

      Timestamp of status change.

      format: date-time

    - `stop_details: BetaManagedAgentsSessionRefusalStopDetails or null`

      Structured information about why the session stopped. `null` when there is nothing more to report.

      - `type: "refusal"`

      - `category: "cyber" or "bio" or "frontier_llm" or 3 more or null`

        The policy category that triggered the refusal, or `null` when there is no named category. New values can be added over time.

        - `"cyber"`

        - `"bio"`

        - `"frontier_llm"`

        - `"reasoning_extraction"`

        - `"general_harms"`

        - `"cryptanalysis"`

      - `explanation: string or null`

        Human-readable explanation of the refusal, or `null` when none is available. The wording can change, so do not parse it.

    - `stop_reason: BetaManagedAgentsSessionEndTurn or BetaManagedAgentsSessionRequiresAction or BetaManagedAgentsSessionRetriesExhausted or 2 more`

      - `BetaManagedAgentsSessionEndTurn object`

        The agent completed its turn naturally and is ready for the next user message.

        - `type: "end_turn"`

      - `BetaManagedAgentsSessionRequiresAction object`

        The agent is idle waiting on one or more blocking user-input events (tool confirmation, custom tool result, etc.). Resolving all of them transitions the session back to running. If the session has `async_tools` enabled, it can also go back to running after some of them are resolved, after an accepted `user.message`, or with no input from the client.

        - `type: "requires_action"`

        - `event_ids: array of string`

          The ids of events the agent is blocked on. Resolving fewer than all re-emits `session.status_idle` with the remainder. If the session has `async_tools` enabled, it can go to `running` first, and the next idle event can list other ids. Several idle events can list the same id, so execute each call only once.

      - `BetaManagedAgentsSessionRetriesExhausted object`

        The turn ended because repeated errors exhausted the retry budget or an error escalated to `retry_status: 'exhausted'`.

        - `type: "retries_exhausted"`

      - `BetaManagedAgentsSessionBudgetReached object`

        The agent stopped because the session's tracked list cost reached its budget, or because its usage includes a model with no list price (which the budget cannot measure). Raise the budget to continue — or, if raising is rejected because a model has no list price, remove the budget.

        - `type: "budget_reached"`

      - `BetaManagedAgentsSessionRefusal object`

        The turn ended because the model's response was refused, for example by a safety classifier.

        - `type: "refusal"`

  - `BetaManagedAgentsSessionStatusTerminatedEvent object`

    Indicates the session has terminated, either due to an error or completion.

    - `type: "session.status_terminated"`

    - `id: string`

      Unique identifier for this event.

    - `processed_at: string`

      Timestamp of status change.

      format: date-time

  - `BetaManagedAgentsSessionThreadCreatedEvent object`

    Emitted when a child thread is created. Written to the parent thread's output stream so clients observing the session see child creation.

    - `type: "session.thread_created"`

    - `id: string`

      Unique identifier for this event.

    - `agent_name: string`

      Name of the callable agent the thread runs.

    - `processed_at: string`

      Timestamp when the thread was created.

      format: date-time

    - `session_thread_id: string`

      Public `sthr_` ID of the newly created thread.

    - `workflow_run_id: string or null`

      Identifier of the workflow run that created the thread, or `null` for any other thread.

  - `BetaManagedAgentsSessionThreadStatusRunningEvent object`

    A session thread has begun executing. Emitted on the thread's own stream and cross-posted to the primary stream for child threads.

    - `type: "session.thread_status_running"`

    - `id: string`

      Unique identifier for this event.

    - `agent_name: string`

      Name of the agent the thread runs.

    - `processed_at: string`

      Timestamp of the status transition.

      format: date-time

    - `session_thread_id: string`

      Public sthr_ ID of the thread that started running.

  - `BetaManagedAgentsSessionThreadStatusIdleEvent object`

    A session thread has yielded and is awaiting input. Emitted on the thread's own stream and cross-posted to the primary stream for child threads.

    - `type: "session.thread_status_idle"`

    - `id: string`

      Unique identifier for this event.

    - `agent_name: string`

      Name of the agent the thread runs.

    - `processed_at: string`

      Timestamp of the status transition.

      format: date-time

    - `session_thread_id: string`

      Public sthr_ ID of the thread that went idle.

    - `stop_details: BetaManagedAgentsSessionRefusalStopDetails or null`

      Structured information about why the thread stopped. `null` when there is nothing more to report.

    - `stop_reason: BetaManagedAgentsSessionEndTurn or BetaManagedAgentsSessionRequiresAction or BetaManagedAgentsSessionRetriesExhausted or 2 more`

      - `BetaManagedAgentsSessionEndTurn object`

        The agent completed its turn naturally and is ready for the next user message.

      - `BetaManagedAgentsSessionRequiresAction object`

        The agent is idle waiting on one or more blocking user-input events (tool confirmation, custom tool result, etc.). Resolving all of them transitions the session back to running. If the session has `async_tools` enabled, it can also go back to running after some of them are resolved, after an accepted `user.message`, or with no input from the client.

      - `BetaManagedAgentsSessionRetriesExhausted object`

        The turn ended because repeated errors exhausted the retry budget or an error escalated to `retry_status: 'exhausted'`.

      - `BetaManagedAgentsSessionBudgetReached object`

        The agent stopped because the session's tracked list cost reached its budget, or because its usage includes a model with no list price (which the budget cannot measure). Raise the budget to continue — or, if raising is rejected because a model has no list price, remove the budget.

      - `BetaManagedAgentsSessionRefusal object`

        The turn ended because the model's response was refused, for example by a safety classifier.

  - `BetaManagedAgentsSessionThreadStatusTerminatedEvent object`

    A session thread has terminated and will accept no further input. Emitted on the thread's own stream and cross-posted to the primary stream for child threads.

    - `type: "session.thread_status_terminated"`

    - `id: string`

      Unique identifier for this event.

    - `agent_name: string`

      Name of the agent the thread runs.

    - `processed_at: string`

      Timestamp of the status transition.

      format: date-time

    - `session_thread_id: string`

      Public sthr_ ID of the thread that terminated.

  - `BetaManagedAgentsSessionThreadStatusRescheduledEvent object`

    A session thread hit a transient error and is retrying automatically. Emitted on the thread's own stream and cross-posted to the primary stream for child threads.

    - `type: "session.thread_status_rescheduled"`

    - `id: string`

      Unique identifier for this event.

    - `agent_name: string`

      Name of the agent the thread runs.

    - `processed_at: string`

      Timestamp of the status transition.

      format: date-time

    - `session_thread_id: string`

      Public sthr_ ID of the thread that is retrying.

  - `BetaManagedAgentsBedrockSessionUpdatedEvent object`

    Emitted when a session update changed at least one field. The new configuration applies from the next turn.

    - `type: "session.updated"`

    - `id: string`

      Unique identifier for this event.

      pattern: ^sevt_(local_)?01[1-9A-HJ-NP-Za-km-z]{22}$

    - `processed_at: string`

      Timestamp when the update was applied.

      format: date-time

    - `sent_by: BetaManagedAgentsCallerIdentity or null`

      The caller that made the update. Null when none was recorded.

    - `agent: optional BetaManagedAgentsBedrockSessionAgent`

      The session's effective agent configuration after the update. Present only when the update changed `agent` (tools or mcp_servers); when present it is the full materialised snapshot, not a diff.

      - `type: "agent"`

      - `id: string`

        Unique identifier of the agent.

      - `description: string or null`

        Description of what the agent does. Null if unset.

      - `mcp_servers: array of BetaManagedAgentsGatewayMCPServer`

        MCP servers the agent connects to.

        - `BetaManagedAgentsAWSAgentCoreGatewayMCPServer object`

          MCP server connection through an Amazon Bedrock AgentCore gateway as returned in API responses.

          - `type: "aws_agentcore_gateway"`

          - `gateway_arn: string`

            ARN of the gateway.

          - `name: string`

            Unique name of this server, referenced by mcp_toolset configurations.

      - `model: BetaManagedAgentsModelConfig`

        Model the agent uses.

        - `id: BetaManagedAgentsModel`

          The model that will power your agent.

          See [models](https://docs.anthropic.com/en/docs/models-overview) for additional details and options.

          - `"claude-opus-5-6"`

            Powerful intelligence for coding, knowledge work, and long-running agents

          - `"claude-sonnet-5-6"`

            Efficient model for coding and agents

          - `"claude-fable-5-2"`

            Built for the most ambitious work in coding, enterprise workflows, and the sciences

          - `"claude-haiku-5-5"`

            Fastest model for high-volume, real-time tasks

          - `"claude-sonnet-5-5"`

            Efficient model for coding and agents

          - `"claude-opus-5-5"`

            Powerful intelligence for coding, knowledge work, and long-running agents

          - `"claude-fable-5-1"`

            Frontier intelligence for ambitious tasks across coding, scientific discovery, and enterprise workflows

          - `"claude-sonnet-5"`

            Efficient model for coding and agents

          - `"claude-fable-5"`

            Next generation of intelligence for the hardest knowledge work and coding problems

          - `"claude-opus-5"`

            Powerful intelligence for long-running agents and coding

          - `"claude-opus-4-8"`

            Powerful intelligence for long-running agents and coding

          - `"claude-opus-4-7"`

            Powerful intelligence for long-running agents and coding

          - `"claude-opus-4-6"`

            Powerful intelligence for long-running agents and coding

          - `"claude-sonnet-4-6"`

            Best combination of speed and intelligence

          - `"claude-haiku-4-5"`

          - `"claude-haiku-4-5-20251001"`

          - `"claude-opus-4-5"`

            **Deprecated**: Will reach end-of-life on January 22, 2027. Please migrate to claude-opus-5-5. Visit https://docs.anthropic.com/en/docs/resources/model-deprecations for more information.

            Powerful intelligence for long-running agents and coding

          - `"claude-opus-4-5-20251101"`

            **Deprecated**: Will reach end-of-life on January 22, 2027. Please migrate to claude-opus-5-5. Visit https://docs.anthropic.com/en/docs/resources/model-deprecations for more information.

            Powerful intelligence for long-running agents and coding

          - `string`

        - `effort: optional BetaManagedAgentsEffortLow or BetaManagedAgentsEffortMedium or BetaManagedAgentsEffortHigh or 2 more`

          How hard Claude works on each inference call. One of `low`, `medium`, `high`, `xhigh`, `max`. Always present; resolved to the per-model default at save time when not supplied.

          - `BetaManagedAgentsEffortLow object`

            Low effort. Favors latency over reasoning depth.

            - `type: "low"`

          - `BetaManagedAgentsEffortMedium object`

            Medium effort. Balances latency and reasoning depth.

            - `type: "medium"`

          - `BetaManagedAgentsEffortHigh object`

            High effort. Favors reasoning depth.

            - `type: "high"`

          - `BetaManagedAgentsEffortXHigh object`

            Extra-high effort. Not all models accept this level.

            - `type: "xhigh"`

          - `BetaManagedAgentsEffortMax object`

            Maximum effort. Favors reasoning depth over latency.

            - `type: "max"`

        - `inference_geo: optional string`

          Geographic region for model inference. When unset, requests fall through to the workspace's default_inference_geo.

        - `speed: optional "standard" or "fast"`

          Inference speed mode. `fast` provides significantly faster output token generation at premium pricing. Defaults to `standard`. Not all models support `fast`; invalid combinations are rejected at create time.

          - `"standard"`

          - `"fast"`

      - `multiagent: BetaManagedAgentsBedrockSessionMultiagent or null`

        Resolved multiagent orchestration configuration. Null when the agent is single-threaded.

        - `BetaManagedAgentsBedrockSessionMultiagentCoordinator object`

          Resolved coordinator topology with full agent definitions for each roster member.

          - `type: "coordinator"`

          - `agents: array of BetaManagedAgentsBedrockSessionRosterEntry`

            Full `agent` definitions the coordinator may spawn as session threads.

            - `BetaManagedAgentsBedrockSessionThreadAgent object`

              Resolved `agent` definition for a single `session_thread` on Amazon Bedrock. Snapshot of the agent at thread creation time. The multiagent roster is not repeated here; read it from the session's `agent`.

              - `type: "agent"`

              - `id: string`

                Unique identifier of the agent.

              - `description: string or null`

                Description of what the agent does. Null if unset.

              - `mcp_servers: array of BetaManagedAgentsGatewayMCPServer`

                MCP servers the agent connects to.

                - `BetaManagedAgentsAWSAgentCoreGatewayMCPServer object`

                  MCP server connection through an Amazon Bedrock AgentCore gateway as returned in API responses.

              - `model: BetaManagedAgentsModelConfig`

                Model the agent uses.

              - `name: string`

                Human-readable name of the agent.

              - `skills: array of BetaManagedAgentsSandboxSkill`

                Folders of skills available to the agent, with `{session_id}` filled in.

                - `BetaManagedAgentsSandboxPathSkill object`

                  A folder in the session's sandbox that contains skills, as returned in API responses.

                  - `type: "sandbox_path"`

                  - `path: string`

                    Absolute path of the folder.

                - `BetaManagedAgentsS3MountSkill object`

                  An S3 folder that contains skills, as returned in API responses.

                  - `type: "s3_mount"`

                  - `mount_path: string`

                    Where the folder is mounted in the sandbox.

                  - `region: string`

                    AWS Region of the bucket.

                  - `s3_uri: string`

                    The S3 folder, with exactly one trailing `/`. `{session_id}` is returned as written.

              - `system: string or null`

                System prompt. Null if unset.

              - `tools: array of BetaManagedAgentsBedrockAgentTool`

                Tool configurations available to the agent.

                - `BetaManagedAgentsAgentToolset20260401 object`

                  - `type: "agent_toolset_20260401"`

                  - `configs: array of BetaManagedAgentsAgentToolConfig`

                    - `BetaManagedAgentsBashToolConfig object`

                      Configuration for the bash tool.

                      - `type: "bash"`

                      - `enabled: boolean`

                      - `name: "bash"`

                      - `permission_policy: BetaManagedAgentsAlwaysAllowPolicy or BetaManagedAgentsAlwaysAskPolicy or BetaManagedAgentsAutoPolicy`

                        Permission policy for tool execution.

                        - `BetaManagedAgentsAlwaysAllowPolicy object`

                          Tool calls are automatically approved without user confirmation.

                          - `type: "always_allow"`

                        - `BetaManagedAgentsAlwaysAskPolicy object`

                          Tool calls require user confirmation before execution.

                          - `type: "always_ask"`

                        - `BetaManagedAgentsAutoPolicy object`

                          The server decides each tool call individually: it judges, from the tool, its input, and the session content so far, whether the call is safe to execute or high-risk, and evaluates it to allow when judged safe and to deny when judged high-risk. A call the server cannot reach a judgement on evaluates to ask, or for some causes to deny, for example when the organization is out of credits or has reached a spend limit.

                          - `type: "auto"`

                    - `BetaManagedAgentsEditToolConfig object`

                      Configuration for the edit tool.

                      - `type: "edit"`

                      - `enabled: boolean`

                      - `name: "edit"`

                      - `permission_policy: BetaManagedAgentsAlwaysAllowPolicy or BetaManagedAgentsAlwaysAskPolicy or BetaManagedAgentsAutoPolicy`

                        Permission policy for tool execution.

                        - `BetaManagedAgentsAlwaysAllowPolicy object`

                          Tool calls are automatically approved without user confirmation.

                        - `BetaManagedAgentsAlwaysAskPolicy object`

                          Tool calls require user confirmation before execution.

                        - `BetaManagedAgentsAutoPolicy object`

                          The server decides each tool call individually: it judges, from the tool, its input, and the session content so far, whether the call is safe to execute or high-risk, and evaluates it to allow when judged safe and to deny when judged high-risk. A call the server cannot reach a judgement on evaluates to ask, or for some causes to deny, for example when the organization is out of credits or has reached a spend limit.

                    - `BetaManagedAgentsReadToolConfig object`

                      Configuration for the read tool.

                      - `type: "read"`

                      - `enabled: boolean`

                      - `name: "read"`

                      - `permission_policy: BetaManagedAgentsAlwaysAllowPolicy or BetaManagedAgentsAlwaysAskPolicy or BetaManagedAgentsAutoPolicy`

                        Permission policy for tool execution.

                        - `BetaManagedAgentsAlwaysAllowPolicy object`

                          Tool calls are automatically approved without user confirmation.

                        - `BetaManagedAgentsAlwaysAskPolicy object`

                          Tool calls require user confirmation before execution.

                        - `BetaManagedAgentsAutoPolicy object`

                          The server decides each tool call individually: it judges, from the tool, its input, and the session content so far, whether the call is safe to execute or high-risk, and evaluates it to allow when judged safe and to deny when judged high-risk. A call the server cannot reach a judgement on evaluates to ask, or for some causes to deny, for example when the organization is out of credits or has reached a spend limit.

                    - `BetaManagedAgentsWriteToolConfig object`

                      Configuration for the write tool.

                      - `type: "write"`

                      - `enabled: boolean`

                      - `name: "write"`

                      - `permission_policy: BetaManagedAgentsAlwaysAllowPolicy or BetaManagedAgentsAlwaysAskPolicy or BetaManagedAgentsAutoPolicy`

                        Permission policy for tool execution.

                        - `BetaManagedAgentsAlwaysAllowPolicy object`

                          Tool calls are automatically approved without user confirmation.

                        - `BetaManagedAgentsAlwaysAskPolicy object`

                          Tool calls require user confirmation before execution.

                        - `BetaManagedAgentsAutoPolicy object`

                          The server decides each tool call individually: it judges, from the tool, its input, and the session content so far, whether the call is safe to execute or high-risk, and evaluates it to allow when judged safe and to deny when judged high-risk. A call the server cannot reach a judgement on evaluates to ask, or for some causes to deny, for example when the organization is out of credits or has reached a spend limit.

                    - `BetaManagedAgentsGlobToolConfig object`

                      Configuration for the glob tool.

                      - `type: "glob"`

                      - `enabled: boolean`

                      - `name: "glob"`

                      - `permission_policy: BetaManagedAgentsAlwaysAllowPolicy or BetaManagedAgentsAlwaysAskPolicy or BetaManagedAgentsAutoPolicy`

                        Permission policy for tool execution.

                        - `BetaManagedAgentsAlwaysAllowPolicy object`

                          Tool calls are automatically approved without user confirmation.

                        - `BetaManagedAgentsAlwaysAskPolicy object`

                          Tool calls require user confirmation before execution.

                        - `BetaManagedAgentsAutoPolicy object`

                          The server decides each tool call individually: it judges, from the tool, its input, and the session content so far, whether the call is safe to execute or high-risk, and evaluates it to allow when judged safe and to deny when judged high-risk. A call the server cannot reach a judgement on evaluates to ask, or for some causes to deny, for example when the organization is out of credits or has reached a spend limit.

                    - `BetaManagedAgentsGrepToolConfig object`

                      Configuration for the grep tool.

                      - `type: "grep"`

                      - `enabled: boolean`

                      - `name: "grep"`

                      - `permission_policy: BetaManagedAgentsAlwaysAllowPolicy or BetaManagedAgentsAlwaysAskPolicy or BetaManagedAgentsAutoPolicy`

                        Permission policy for tool execution.

                        - `BetaManagedAgentsAlwaysAllowPolicy object`

                          Tool calls are automatically approved without user confirmation.

                        - `BetaManagedAgentsAlwaysAskPolicy object`

                          Tool calls require user confirmation before execution.

                        - `BetaManagedAgentsAutoPolicy object`

                          The server decides each tool call individually: it judges, from the tool, its input, and the session content so far, whether the call is safe to execute or high-risk, and evaluates it to allow when judged safe and to deny when judged high-risk. A call the server cannot reach a judgement on evaluates to ask, or for some causes to deny, for example when the organization is out of credits or has reached a spend limit.

                    - `BetaManagedAgentsWebFetchToolConfig object`

                      Configuration for the web_fetch tool.

                      - `type: "web_fetch"`

                      - `enabled: boolean`

                      - `name: "web_fetch"`

                      - `permission_policy: BetaManagedAgentsAlwaysAllowPolicy or BetaManagedAgentsAlwaysAskPolicy or BetaManagedAgentsAutoPolicy`

                        Permission policy for tool execution.

                        - `BetaManagedAgentsAlwaysAllowPolicy object`

                          Tool calls are automatically approved without user confirmation.

                        - `BetaManagedAgentsAlwaysAskPolicy object`

                          Tool calls require user confirmation before execution.

                        - `BetaManagedAgentsAutoPolicy object`

                          The server decides each tool call individually: it judges, from the tool, its input, and the session content so far, whether the call is safe to execute or high-risk, and evaluates it to allow when judged safe and to deny when judged high-risk. A call the server cannot reach a judgement on evaluates to ask, or for some causes to deny, for example when the organization is out of credits or has reached a spend limit.

                      - `url_sources: BetaManagedAgentsWebFetchURLSources or null`

                        Which sources contribute URLs the tool may fetch, always in the object form. Null when not set, which allows every source.

                        - `client_tool_results: BetaManagedAgentsWebFetchURLSourceToolFilter or null`

                          Which custom tools' results contribute URLs that may be fetched. Null when not set, which allows every custom tool's results.

                          - `BetaManagedAgentsWebFetchURLSourceAll object`

                            Every URL from this source may be fetched. This is the default.

                            - `type: "all"`

                          - `BetaManagedAgentsWebFetchURLSourceNone object`

                            This source contributes no URLs that may be fetched.

                            - `type: "none"`

                          - `BetaManagedAgentsWebFetchURLSourceOnly object`

                            Only the named tools' results contribute URLs that may be fetched.

                            - `type: "only"`

                            - `tools: array of BetaManagedAgentsWebFetchURLSourceToolReference`

                              The tools whose results contribute. Between 1 and 128 entries, each with a different name. An empty list is rejected; use "none" to allow no tool's results.

                              - `type: "tool_reference"`

                                Must be "tool_reference".

                              - `name: string`

                                Name of the tool. Compared exactly, so upper and lower case letters are different.

                                minLength: 1, maxLength: 128

                          - `BetaManagedAgentsWebFetchURLSourceExcept object`

                            Every tool's results contribute URLs that may be fetched, except the named tools' results.

                            - `type: "except"`

                            - `tools: array of BetaManagedAgentsWebFetchURLSourceToolReference`

                              The tools whose results do not contribute. Between 1 and 128 entries, each with a different name. An empty list is rejected; use "all" to leave out no tool's results.

                              - `type: "tool_reference"`

                                Must be "tool_reference".

                              - `name: string`

                                Name of the tool. Compared exactly, so upper and lower case letters are different.

                                minLength: 1, maxLength: 128

                        - `server_tool_results: BetaManagedAgentsWebFetchURLSourceToolFilter or null`

                          Which of the web_search and web_fetch tools' results contribute URLs that may be fetched. Null when not set, which allows both.

                        - `user_input: BetaManagedAgentsWebFetchURLSourceUserInput or null`

                          Whether URLs in the text of user messages may be fetched. Null when not set, which allows them.

                          - `BetaManagedAgentsWebFetchURLSourceAll object`

                            Every URL from this source may be fetched. This is the default.

                          - `BetaManagedAgentsWebFetchURLSourceNone object`

                            This source contributes no URLs that may be fetched.

                      - `allowed_domains: optional array of string`

                      - `blocked_domains: optional array of string`

                      - `max_content_tokens: optional number or null`

                        format: int32

                    - `BetaManagedAgentsWebSearchToolConfig object`

                      Configuration for the web_search tool.

                      - `type: "web_search"`

                      - `enabled: boolean`

                      - `name: "web_search"`

                      - `permission_policy: BetaManagedAgentsAlwaysAllowPolicy or BetaManagedAgentsAlwaysAskPolicy or BetaManagedAgentsAutoPolicy`

                        Permission policy for tool execution.

                        - `BetaManagedAgentsAlwaysAllowPolicy object`

                          Tool calls are automatically approved without user confirmation.

                        - `BetaManagedAgentsAlwaysAskPolicy object`

                          Tool calls require user confirmation before execution.

                        - `BetaManagedAgentsAutoPolicy object`

                          The server decides each tool call individually: it judges, from the tool, its input, and the session content so far, whether the call is safe to execute or high-risk, and evaluates it to allow when judged safe and to deny when judged high-risk. A call the server cannot reach a judgement on evaluates to ask, or for some causes to deny, for example when the organization is out of credits or has reached a spend limit.

                      - `allowed_domains: optional array of string`

                      - `blocked_domains: optional array of string`

                      - `user_location: optional BetaManagedAgentsUserLocation or null`

                        Approximate user location for search result localization.

                        - `type: "approximate"`

                          Location precision. Only "approximate" is supported.

                        - `city: optional string or null`

                          City name.

                          minLength: 1, maxLength: 255

                        - `country: optional string or null`

                          Two-letter ISO 3166-1 country code, uppercase.

                          pattern: ^[A-Z]{2}$

                        - `region: optional string or null`

                          Region or state name.

                          minLength: 1, maxLength: 255

                        - `timezone: optional string or null`

                          IANA timezone identifier, e.g. "America/Los_Angeles".

                          minLength: 1, maxLength: 255

                  - `default_config: BetaManagedAgentsAgentToolsetDefaultConfig`

                    Resolved default configuration for agent tools.

                    - `enabled: boolean`

                    - `permission_policy: BetaManagedAgentsAlwaysAllowPolicy or BetaManagedAgentsAlwaysAskPolicy or BetaManagedAgentsAutoPolicy`

                      Permission policy for tool execution.

                      - `BetaManagedAgentsAlwaysAllowPolicy object`

                        Tool calls are automatically approved without user confirmation.

                      - `BetaManagedAgentsAlwaysAskPolicy object`

                        Tool calls require user confirmation before execution.

                      - `BetaManagedAgentsAutoPolicy object`

                        The server decides each tool call individually: it judges, from the tool, its input, and the session content so far, whether the call is safe to execute or high-risk, and evaluates it to allow when judged safe and to deny when judged high-risk. A call the server cannot reach a judgement on evaluates to ask, or for some causes to deny, for example when the organization is out of credits or has reached a spend limit.

                - `BetaManagedAgentsMCPToolset object`

                  - `type: "mcp_toolset"`

                  - `configs: array of BetaManagedAgentsMCPToolConfig`

                    - `enabled: boolean`

                    - `name: string`

                    - `permission_policy: BetaManagedAgentsAlwaysAllowPolicy or BetaManagedAgentsAlwaysAskPolicy or BetaManagedAgentsAutoPolicy`

                      Permission policy for tool execution.

                      - `BetaManagedAgentsAlwaysAllowPolicy object`

                        Tool calls are automatically approved without user confirmation.

                      - `BetaManagedAgentsAlwaysAskPolicy object`

                        Tool calls require user confirmation before execution.

                      - `BetaManagedAgentsAutoPolicy object`

                        The server decides each tool call individually: it judges, from the tool, its input, and the session content so far, whether the call is safe to execute or high-risk, and evaluates it to allow when judged safe and to deny when judged high-risk. A call the server cannot reach a judgement on evaluates to ask, or for some causes to deny, for example when the organization is out of credits or has reached a spend limit.

                  - `default_config: BetaManagedAgentsMCPToolsetDefaultConfig`

                    Resolved default configuration for all tools from an MCP server.

                    - `enabled: boolean`

                    - `permission_policy: BetaManagedAgentsAlwaysAllowPolicy or BetaManagedAgentsAlwaysAskPolicy or BetaManagedAgentsAutoPolicy`

                      Permission policy for tool execution.

                      - `BetaManagedAgentsAlwaysAllowPolicy object`

                        Tool calls are automatically approved without user confirmation.

                      - `BetaManagedAgentsAlwaysAskPolicy object`

                        Tool calls require user confirmation before execution.

                      - `BetaManagedAgentsAutoPolicy object`

                        The server decides each tool call individually: it judges, from the tool, its input, and the session content so far, whether the call is safe to execute or high-risk, and evaluates it to allow when judged safe and to deny when judged high-risk. A call the server cannot reach a judgement on evaluates to ask, or for some causes to deny, for example when the organization is out of credits or has reached a spend limit.

                  - `mcp_server_name: string`

                - `BetaManagedAgentsCustomTool object`

                  A custom tool as returned in API responses.

                  - `type: "custom"`

                  - `description: string`

                  - `input_schema: BetaManagedAgentsCustomToolInputSchema`

                    JSON Schema for custom tool input parameters.

                    - `type: "object"`

                    - `properties: optional map[unknown] or null`

                    - `required: optional array of string or null`

                  - `name: string`

                  - `permission_policy: optional BetaManagedAgentsAlwaysAllowPolicy or BetaManagedAgentsAlwaysAskPolicy or BetaManagedAgentsAutoPolicy`

                    Permission policy for this tool. Can be absent when none was set, which means always_allow.

                    - `BetaManagedAgentsAlwaysAllowPolicy object`

                      Tool calls are automatically approved without user confirmation.

                    - `BetaManagedAgentsAlwaysAskPolicy object`

                      Tool calls require user confirmation before execution.

                    - `BetaManagedAgentsAutoPolicy object`

                      The server decides each tool call individually: it judges, from the tool, its input, and the session content so far, whether the call is safe to execute or high-risk, and evaluates it to allow when judged safe and to deny when judged high-risk. A call the server cannot reach a judgement on evaluates to ask, or for some causes to deny, for example when the organization is out of credits or has reached a spend limit.

                - `BetaManagedAgentsMemoryToolset20261030 object`

                  The memory toolset of an agent, with every default filled in.

                  - `type: "memory_toolset_20261030"`

                  - `configs: array of BetaManagedAgentsMemoryToolConfig`

                    The entries the request sent, in its order. Empty if it sent none.

                    - `type: BetaManagedAgentsMemoryToolName`

                      The same value as `name`.

                      - `"memory_list"`

                      - `"memory_read"`

                      - `"memory_search"`

                      - `"memory_write"`

                      - `"memory_str_replace"`

                      - `"memory_append"`

                      - `"memory_delete"`

                    - `enabled: boolean`

                    - `name: BetaManagedAgentsMemoryToolName`

                      Memory tool identifier. `memory_list`, `memory_read` and `memory_search` read. `memory_write`, `memory_str_replace`, `memory_append` and `memory_delete` write.

                    - `permission_policy: BetaManagedAgentsAlwaysAllowPolicy or BetaManagedAgentsAlwaysAskPolicy or BetaManagedAgentsAutoPolicy`

                      Permission policy for tool execution.

                      - `BetaManagedAgentsAlwaysAllowPolicy object`

                        Tool calls are automatically approved without user confirmation.

                      - `BetaManagedAgentsAlwaysAskPolicy object`

                        Tool calls require user confirmation before execution.

                      - `BetaManagedAgentsAutoPolicy object`

                        The server decides each tool call individually: it judges, from the tool, its input, and the session content so far, whether the call is safe to execute or high-risk, and evaluates it to allow when judged safe and to deny when judged high-risk. A call the server cannot reach a judgement on evaluates to ask, or for some causes to deny, for example when the organization is out of credits or has reached a spend limit.

                  - `default_config: BetaManagedAgentsAgentToolsetDefaultConfig`

                    Resolved default configuration for agent tools.

              - `version: number`

                Version of the agent the snapshot was taken from.

                format: int32

      - `name: string`

        Human-readable name of the agent.

      - `skills: array of BetaManagedAgentsSandboxSkill`

        Folders of skills available to the agent, with `{session_id}` filled in.

        - `BetaManagedAgentsSandboxPathSkill object`

          A folder in the session's sandbox that contains skills, as returned in API responses.

        - `BetaManagedAgentsS3MountSkill object`

          An S3 folder that contains skills, as returned in API responses.

      - `system: string or null`

        System prompt. Null if unset.

      - `tools: array of BetaManagedAgentsBedrockAgentTool`

        Tool configurations available to the agent.

        - `BetaManagedAgentsAgentToolset20260401 object`

        - `BetaManagedAgentsMCPToolset object`

        - `BetaManagedAgentsCustomTool object`

          A custom tool as returned in API responses.

        - `BetaManagedAgentsMemoryToolset20261030 object`

          The memory toolset of an agent, with every default filled in.

      - `version: number`

        Version of the agent the session was created from.

        format: int32

    - `budget: optional BetaManagedAgentsBudgetLimit or null`

      The session's budget after the update: the new budget when set or replaced, or null when the update removed it. Present only when the update changed the budget.

      - `type: "limit"`

      - `max_list_cost: BetaMonetaryAmount`

        Maximum list cost the session may accrue. List price is used regardless of any negotiated discount, so the cap fires at or before the actual charge.

        - `amount: string`

          Amount in minor units of the currency, as an integer decimal string with no leading zeros: "2500" is $25.00 and "50" is fifty cents. A string rather than a number so no float rounding is ever applied.

          maxLength: 19, pattern: ^(0|[1-9]\d*)$

        - `currency: BetaCurrency`

          Uppercase ISO-4217 currency code. `USD` is the only currency currently supported; the accepted set is closed and grows only when a new currency is priced.

    - `metadata: optional map[string]`

      The session's full metadata after the update, when this field has entries. If the field is absent or `{}`, the metadata did not change or was cleared. To get the metadata, read the session.

    - `title: optional string`

      The session's new title. Present only when the update changed it.

  - `BetaManagedAgentsSessionDeletedEvent object`

    Emitted when a session has been deleted. Terminates any active event stream — no further events will be emitted for this session.

    - `type: "session.deleted"`

    - `id: string`

      Unique identifier for this event.

    - `processed_at: string`

      Timestamp when the session was deleted.

      format: date-time

  - `BetaManagedAgentsSessionUsageEvent object`

    Periodic snapshot of the session's cumulative usage and tracked list cost.

    - `type: "session.usage"`

    - `id: string`

      Unique identifier for this event.

    - `processed_at: string`

      Timestamp when the snapshot was taken.

      format: date-time

    - `usage: BetaManagedAgentsSessionUsageSnapshot`

      The session's cumulative usage at the snapshot time.

      - `active_seconds: optional number`

        Cumulative time in seconds during which the session had at least one thread in running status. Overlapping activity from concurrent threads is counted once. This is the duration the session's runtime cost is priced on.

        format: double

      - `cache_creation: optional BetaManagedAgentsCacheCreationUsage`

        Tokens used to create prompt cache entries, broken down by cache TTL.

        - `ephemeral_1h_input_tokens: optional number`

          Tokens used to create 1-hour ephemeral cache entries.

          format: int64

        - `ephemeral_5m_input_tokens: optional number`

          Tokens used to create 5-minute ephemeral cache entries.

          format: int64

      - `cache_read_input_tokens: optional number`

        Total tokens read from prompt cache.

        format: int64

      - `input_tokens: optional number`

        Total input tokens consumed across all turns.

        format: int64

      - `list_cost: optional BetaMonetaryAmount`

        Cumulative list cost of the session across all turns, priced at public list rates.

      - `output_tokens: optional number`

        Total output tokens generated across all turns.

        format: int64

      - `server_tool_use: optional BetaManagedAgentsServerToolUsage`

        Cumulative server-executed tool usage across all turns.

        - `web_fetch_requests: optional number`

          Number of server-executed web fetch requests.

          format: int32

        - `web_search_requests: optional number`

          Number of server-executed web search requests.

          format: int32

    - `budget: optional BetaManagedAgentsBudgetLimit or null`

      The session's configured budget at the snapshot time, or null when the session has no budget.

  - `BetaManagedAgentsBedrockAgentMCPElicitationEvent object`

    An MCP server needs a person to act before it can finish a tool call, for example to sign in or give consent at a link. MCP calls this an elicitation. The person is the one who signed in through an identity provider and created the session: the `person_actor` in the session's `created_by`. The service sends this event only on a session that a person created and whose agent names a gateway that takes the person's token. On any other session, for example one whose `created_by` is a `role_actor`, a tool call whose MCP server asks ends with an error result.

    Show the request to the person, then send a `user.mcp_elicitation_response` event. Until then, or until a `user.interrupt` reaches the thread, the call waits. Such an interrupt ends the tool call with an error result, and the service applies no answer after it. The wait has no default answer and no time limit, but you can answer only while the session accepts events: a terminated or archived session accepts none. If the person needs a new link, send `accept`. A new link comes only if the MCP server asks again.

    Act on this event when it arrives. Do not wait for `session.status_idle`, which comes only when every thread is idle. The `session.thread_status_idle` event of the waiting thread has `stop_reason.type` `requires_action`, and its `stop_reason.event_ids` holds this event's id.

    - `type: "agent.mcp_elicitation"`

    - `id: string`

      Identifier for this event. A child thread's event has two copies, one in each stream, with the same id. A `user.mcp_elicitation_response` names it in `mcp_elicitation_id`.

      pattern: ^sevt_(local_)?01[1-9A-HJ-NP-Za-km-z]{22}$

    - `mcp_server_name: string`

      Name of the MCP server that asks. It is the same name as on the `agent.mcp_tool_use` event of the waiting call, and it names an entry of `mcp_servers` on the agent whose thread made the call.

    - `mcp_tool_use_id: string`

      The id of the `agent.mcp_tool_use` event of the waiting call. That event has the tool's name. If a child thread made the call, that event may be in the child thread's stream and not in the primary thread's stream. On the primary thread's copy of this event, `session_thread_id` names that thread.

      pattern: ^sevt_(local_)?01[1-9A-HJ-NP-Za-km-z]{22}$

    - `processed_at: string`

      Timestamp when this event was processed.

      format: date-time

    - `request: BetaManagedAgentsBedrockMCPElicitationRequest`

      What the MCP server asks the person to do.

      - `BetaManagedAgentsBedrockMCPElicitationURLRequest object`

        A link that the MCP server asks the person to open. The MCP server writes both the link and the message, and the service checks the form of the link and its host, not the page that it leads to. Every AWS account shares that host, so the host does not show who made the link or where it leads. Treat the link and the message as untrusted content from the MCP server. Show the person the whole link and which MCP server asks (`mcp_server_name` on the `agent.mcp_elicitation` event). Do not fetch or open the link until the person chooses to. Open it in a browser view that neither your application nor a model can read.

        - `type: "url"`

        - `message: string`

          Plain text from the MCP server, at most 10,000 characters. Empty when the MCP server gave none. The service takes the link out of this text: a word that holds the link's host reads `[link removed]`, and the whole text reads `[link removed]` when another word holds a part of the link that can be secret. Show it as plain text. Do not turn any address in it into a clickable link.

        - `url: string or null`

          The link, an `https` address of at most 8,192 bytes on the host `bedrock-agentcore.{region}.amazonaws.com`, where `{region}` is the AWS Region in the gateway's `gateway_arn`, with no port, user name or password. Only the person who created the session can read it. Every other caller gets null: to get the link, your application must read this event while signed in as that person.

    - `session_thread_id: string or null`

      The id of the child thread that made the call. It has a value only on the copy of this event in the primary thread's stream. Null on the child thread's own stream, and when the primary thread made the call. Both copies have the same `id`, so answer once.

      pattern: ^sthr_(local_)?01[1-9A-HJ-NP-Za-km-z]{22}$

  - `BetaManagedAgentsBedrockUserMCPElicitationResponseEvent object`

    An answer to an `agent.mcp_elicitation`, as the service returns it. The event list holds only the answer that the service applied. The response to your send-events request holds this event for every answer, even for an answer that the service did not apply.

    - `type: "user.mcp_elicitation_response"`

    - `id: string`

      Unique identifier for this event.

      pattern: ^sevt_(local_)?01[1-9A-HJ-NP-Za-km-z]{22}$

    - `mcp_elicitation_id: string`

      The id of the `agent.mcp_elicitation` event that this answers.

      pattern: ^sevt_(local_)?01[1-9A-HJ-NP-Za-km-z]{22}$

    - `processed_at: string or null`

      Timestamp when the service applied the answer. Null until then, so it is always null in the response to your send-events request.

      format: date-time

    - `response: BetaManagedAgentsBedrockMCPElicitationResponse`

      The answer. More types can be added: if you read a type that you do not recognize, treat the elicitation as answered.

      - `BetaManagedAgentsBedrockMCPElicitationAccept object`

        Send this in any of three cases: your application has completed the consent (see the parameters of `user.mcp_elicitation_response`), the person has already given the same consent at a different link, or the person needs a new link. The service then makes the tool call again with the same input, and writes no second `agent.mcp_tool_use` event. If the tool is by then removed or disabled, or the `mcp_servers` entry of that name has changed, the service does not make the call, and the tool call ends with an error result. If the first call already changed something, that change can happen twice. `accept` does not show that the consent succeeded: only the MCP server knows that, and it can ask again with a new `agent.mcp_elicitation`.

        - `type: "accept"`

      - `BetaManagedAgentsBedrockMCPElicitationDecline object`

        The person said no. The tool call ends with an error result.

        - `type: "decline"`

      - `BetaManagedAgentsBedrockMCPElicitationCancel object`

        The person left without choosing. The tool call ends with an error result.

        - `type: "cancel"`

    - `sent_by: BetaManagedAgentsCallerIdentity or null`

      The caller that sent this event. Null when no sender was recorded.

    - `session_thread_id: string or null`

      The id of the child thread that waited. Null if the primary thread made the call. It can also be null in the response to your send-events request, for an answer that the service did not apply. This event is in the primary thread's stream.

      pattern: ^sthr_(local_)?01[1-9A-HJ-NP-Za-km-z]{22}$

  - `BetaManagedAgentsSpanModelRequestStartEvent object`

    Emitted when a model request is initiated by the agent.

    - `type: "span.model_request_start"`

    - `id: string`

      Unique identifier for this event.

    - `processed_at: string`

      Timestamp when the model request started.

      format: date-time

  - `BetaManagedAgentsSpanModelRequestEndEvent object`

    Emitted when a model request completes.

    - `type: "span.model_request_end"`

    - `id: string`

      Unique identifier for this event.

    - `is_error: boolean or null`

      Whether the model request resulted in an error.

    - `model_request_start_id: string`

      The id of the corresponding `span.model_request_start` event.

    - `model_usage: BetaManagedAgentsSpanModelUsage`

      Token usage for this model request.

      - `cache_creation_input_tokens: number`

        Tokens used to create prompt cache in this request.

        format: int32

      - `cache_read_input_tokens: number`

        Tokens read from prompt cache in this request.

        format: int32

      - `input_tokens: number`

        Input tokens consumed by this request.

        format: int32

      - `output_tokens: number`

        Output tokens generated by this request.

        format: int32

      - `speed: optional "standard" or "fast" or null`

        Inference speed tier this request actually ran at. Mirrors `usage.speed` on /v1/messages. Only present when the fast-mode beta is active.

        - `"standard"`

        - `"fast"`

    - `processed_at: string`

      Timestamp when the model request completed.

      format: date-time

  - `BetaManagedAgentsSpanOutcomeEvaluationStartEvent object`

    Emitted when an outcome evaluation cycle begins.

    - `type: "span.outcome_evaluation_start"`

    - `id: string`

      Unique identifier for this event.

    - `iteration: number`

      0-indexed revision cycle. 0 is the first evaluation; 1 is the re-evaluation after the first revision; etc.

      format: int32

    - `outcome_id: string`

      The `outc_` ID of the outcome being evaluated.

    - `processed_at: string`

      Timestamp when outcome evaluation started.

      format: date-time

  - `BetaManagedAgentsSpanOutcomeEvaluationOngoingEvent object`

    Periodic heartbeat emitted while an outcome evaluation cycle is in progress. Distinguishes 'evaluation is actively running' from 'evaluation is stuck' between the corresponding `span.outcome_evaluation_start` and `span.outcome_evaluation_end` events.

    - `type: "span.outcome_evaluation_ongoing"`

    - `id: string`

      Unique identifier for this event.

    - `iteration: number`

      0-indexed revision cycle, matching the corresponding `span.outcome_evaluation_start`.

      format: int32

    - `outcome_id: string`

      The `outc_` ID of the outcome being evaluated.

    - `processed_at: string`

      Timestamp when this heartbeat was emitted.

      format: date-time

  - `BetaManagedAgentsSpanOutcomeEvaluationEndEvent object`

    Emitted when an outcome evaluation cycle completes. Carries the verdict and aggregate token usage. A verdict of `needs_revision` means another evaluation cycle follows; `satisfied`, `max_iterations_reached`, `failed`, or `interrupted` are terminal — no further evaluation cycles follow.

    - `type: "span.outcome_evaluation_end"`

    - `id: string`

      Unique identifier for this event.

    - `explanation: string`

      Human-readable explanation of the verdict. For `needs_revision`, describes which criteria failed and why.

    - `iteration: number`

      0-indexed revision cycle, matching the corresponding `span.outcome_evaluation_start`.

      format: int32

    - `outcome_evaluation_start_id: string`

      The id of the corresponding `span.outcome_evaluation_start` event.

    - `outcome_id: string`

      The `outc_` ID of the outcome being evaluated.

    - `processed_at: string`

      Timestamp when outcome evaluation ended.

      format: date-time

    - `result: string`

      Evaluation verdict. 'satisfied': criteria met, session goes idle. 'needs_revision': criteria not met, another revision cycle follows. 'max_iterations_reached': evaluation budget exhausted with criteria still unmet — one final acknowledgment turn follows before the session goes idle, but no further evaluation runs. 'failed': grader determined the rubric does not apply to the deliverables. 'interrupted': user sent an interrupt while evaluation was in progress.

    - `usage: BetaManagedAgentsSpanModelUsage`

      Aggregate token usage for this evaluation cycle. Sums across all grader model requests within the cycle.

- `next_page: optional string`

  Opaque cursor for the next page. Omitted when there are no more results.

  pattern: ^page_[A-Za-z0-9_-]+$

## Example

```bash
curl https://bedrock.$AWS_REGION.amazonaws.com/anthropic/v1/sessions/$SESSION_ID/events \
    -H 'anthropic-version: 2026-10-21' \
    -H 'anthropic-beta: managed-agents-2026-04-01' \
    --aws-sigv4 "aws:amz:$AWS_REGION:bedrock" \
    --user "$AWS_ACCESS_KEY_ID:$AWS_SECRET_ACCESS_KEY" \
    -H "x-amz-security-token: $AWS_SESSION_TOKEN"
```

### Response (200)

```json
{
  "data": [
    {
      "id": "sevt_011CZkZGPp1iBcp4kaQSihUm",
      "content": [
        {
          "text": "Summarize claim 2291.",
          "type": "text"
        }
      ],
      "sent_by": {
        "arn": "arn:aws:iam::111122223333:role/ExampleRole",
        "role_id": "AROAEXAMPLEID",
        "type": "role_actor"
      },
      "type": "user.message",
      "processed_at": "2026-03-15T10:00:00Z"
    }
  ],
  "next_page": "page_N"
}
```