---
title: List Events
url: https://platform.claude.com/docs/en/api/beta/sessions/events/list
---

# List Events

See the [Amazon Bedrock version](/docs/en/api/http/beta/bedrock/sessions/events/list.md) of this page.

**GET** `/v1/sessions/{session_id}/events`

List Events

## Path parameters

- `session_id: string`

## Query parameters

- `"created_at[gt]": optional string`

  Return events created after this time (exclusive). Compared against the event's `processed_at` value.

  format: date-time

- `"created_at[gte]": optional string`

  Return events created at or after this time (inclusive). Compared against the event's `processed_at` value.

  format: date-time

- `"created_at[lt]": optional string`

  Return events created before this time (exclusive). Compared against the event's `processed_at` value.

  format: date-time

- `"created_at[lte]": optional string`

  Return events created at or before this time (inclusive). Compared against the event's `processed_at` value.

  format: date-time

- `limit: optional number`

  format: int32, maximum: 1000

- `order: optional "asc" or "desc"`

  Sort direction for results, ordered by the event's `processed_at`. Defaults to `asc` (chronological).

  - `"asc"`

  - `"desc"`

- `page: optional string`

  Opaque pagination cursor from a previous response's `next_page`.

- `"types[]": optional array of BetaManagedAgentsSessionEventType`

  Filter by event type. Values match the `type` field on returned events (for example, `user.message` or `agent.tool_use`). Omit to return all event types.

  - `"user.message"`

  - `"user.interrupt"`

  - `"user.tool_confirmation"`

  - `"user.custom_tool_result"`

  - `"agent.custom_tool_use"`

  - `"agent.message"`

  - `"agent.thinking"`

  - `"agent.mcp_tool_use"`

  - `"agent.mcp_tool_result"`

  - `"agent.tool_use"`

  - `"agent.tool_result"`

  - `"agent.thread_message_received"`

  - `"agent.thread_message_sent"`

  - `"agent.thread_context_compacted"`

  - `"session.error"`

  - `"session.status_rescheduled"`

  - `"session.status_running"`

  - `"session.status_idle"`

  - `"session.status_terminated"`

  - `"session.thread_created"`

  - `"span.outcome_evaluation_start"`

  - `"span.outcome_evaluation_end"`

  - `"span.model_request_start"`

  - `"span.model_request_end"`

  - `"span.outcome_evaluation_ongoing"`

  - `"user.define_outcome"`

  - `"session.thread_status_running"`

  - `"session.thread_status_idle"`

  - `"session.thread_status_terminated"`

  - `"user.tool_result"`

  - `"session.thread_status_rescheduled"`

  - `"session.updated"`

  - `"system.message"`

  - `"session.usage"`

  - `"workflow_run.created"`

  - `"workflow_run.status_running"`

  - `"workflow_run.status_idle"`

  - `"workflow_run.status_ended"`

  - `"workflow_run.error"`

  - `"workflow_run.phase_started"`

  - `"workflow_run.phase_ended"`

## Headers

- `"anthropic-version": optional string`

  The version of the Claude API you want to use.

  Read more about versioning and our version history [here](https://platform.claude.com/docs/en/api/versioning?sdk=http).

- `"anthropic-beta": optional array of AnthropicBeta`

  This endpoint is in beta: requests must send `managed-agents-2026-04-01` in this header.

  - `string`

  - `"computer-use-2024-10-22"`

  - `"computer-use-2025-01-24"`

  - `"output-128k-2025-02-19"`

  - `"mcp-client-2025-04-04"`

  - `"mcp-client-2025-11-20"`

  - `"dev-full-thinking-2025-05-14"`

  - `"interleaved-thinking-2025-05-14"`

  - `"code-execution-2025-05-22"`

  - `"context-1m-2025-08-07"`

  - `"context-management-2025-06-27"`

  - `"model-context-window-exceeded-2025-08-26"`

  - `"fast-mode-2026-02-01"`

  - `"output-300k-2026-03-24"`

  - `"user-profiles-2026-03-24"`

  - `"user-profiles-2026-08-18"`

  - `"user-profiles-2026-09-04"`

  - `"advisor-tool-2026-03-01"`

  - `"managed-agents-2026-04-01"`

  - `"dreaming-2026-04-21"`

  - `"thinking-token-count-2026-05-13"`

  - `"server-side-fallback-2026-06-01"`

  - `"server-side-fallback-2026-07-01"`

  - `"fallback-credit-2026-06-01"`

  - `"fallback-credit-2026-07-01"`

  - `"agent-memory-2026-07-22"`

  - `"mid-conversation-tool-changes-2026-07-01"`

  - `"compact-2026-01-12"`

  - `"computer-use-2025-11-24"`

  - `"mcp-tunnels-2026-06-22"`

  - `"structured-outputs-2025-11-13"`

  - `"task-budgets-2026-03-13"`

  - `"thinking-display-updates-2026-08-18"`

  - `"mid-conversation-output-config-2026-07-01"`

  - `"thinking-binding-controls-2026-08-01"`

  - `"mid-conversation-system-clear-at-2026-08-21"`

  - `"compact-2026-09-04"`

  - `"inline-tools-2026-09-15"`

  - `"mcp-client-2026-09-15"`

  - `"ce-plugins-2026-09-01"`

  - `"spend-limit-reads-2026-09-26"`

  - `"telemetry-destinations-2026-08-11"`

  - `"webhooks-2026-10-07"`

  - `"admin-user-sign-out-2026-10-08"`

  - `"message-threads-2026-08-12"`

  - `"analytics-usage-cost-2026-08-24"`

  - `"experimental-claude-tag-2026-10-21"`

  - `"admin-ip-allowlist-2026-10-22"`

  - `"ce-claude-code-managed-settings-2026-10-06"`

  - `"ce-connectors-2026-09-16"`

  - `"ce-project-tags-2026-10-09"`

  - `"efs-2026-10-01"`

  - `"google-managed-data-controls-2026-09-01"`

  - `"mcp-client-2026-11-21"`

  - `"platform-efs-attestation-2026-11-05"`

  - `"resumption-2026-10-08"`

  - `"thinking-display-titles-2026-12-01"`

  - `"user-profiles-billing-2026-10-01"`

- `"anthropic-workspace-id": optional string`

  Optional header to select the Workspace for this request. The value is a Workspace ID (for example, `wrkspc_011CZkZaBF1tNoB5wlCeusgy`).

  Only needed for credentials that can act on more than one Workspace. A credential that belongs to a specific Workspace may omit it; if sent, it must match that Workspace.

## Returns

- `data: optional array of BetaManagedAgentsSessionEvent`

  Events for the session, ordered by `processed_at`.

  - `BetaManagedAgentsUserMessageEvent object`

    A user message event in the session conversation.

    - `type: "user.message"`

    - `id: string`

      Unique identifier for this event.

    - `content: array of BetaManagedAgentsTextBlock or BetaManagedAgentsImageBlock or BetaManagedAgentsDocumentBlock or BetaManagedAgentsRedactedBlock`

      Array of content blocks comprising the user message.

      - `BetaManagedAgentsTextBlock object`

        Regular text content.

        - `type: "text"`

        - `text: string`

          The text content.

          minLength: 1

      - `BetaManagedAgentsImageBlock object`

        Image content specified directly as base64 data or as a reference via a URL.

        - `type: "image"`

        - `source: BetaManagedAgentsBase64ImageSource or BetaManagedAgentsURLImageSource or BetaManagedAgentsFileImageSource`

          The source of the image data.

          - `BetaManagedAgentsBase64ImageSource object`

            Base64-encoded image data.

            - `type: "base64"`

            - `data: string`

              Base64-encoded image data.

              minLength: 1

            - `media_type: string`

              MIME type of the image (e.g., "image/png", "image/jpeg", "image/gif", "image/webp").

              minLength: 1

          - `BetaManagedAgentsURLImageSource object`

            Image referenced by URL.

            - `type: "url"`

            - `url: string`

              URL of the image to fetch.

              minLength: 1

          - `BetaManagedAgentsFileImageSource object`

            Image referenced by file ID.

            - `type: "file"`

            - `file_id: string`

              ID of a previously uploaded file.

              minLength: 1

      - `BetaManagedAgentsDocumentBlock object`

        Document content, either specified directly as base64 data, as text, or as a reference via a URL.

        - `type: "document"`

        - `source: BetaManagedAgentsBase64DocumentSource or BetaManagedAgentsPlainTextDocumentSource or BetaManagedAgentsURLDocumentSource or BetaManagedAgentsFileDocumentSource`

          The source of the document data.

          - `BetaManagedAgentsBase64DocumentSource object`

            Base64-encoded document data.

            - `type: "base64"`

            - `data: string`

              Base64-encoded document data.

              minLength: 1

            - `media_type: string`

              MIME type of the document (e.g., "application/pdf").

              minLength: 1

          - `BetaManagedAgentsPlainTextDocumentSource object`

            Plain text document content.

            - `type: "text"`

            - `data: string`

              The plain text content.

              minLength: 1

            - `media_type: "text/plain"`

              MIME type of the text content. Must be "text/plain".

          - `BetaManagedAgentsURLDocumentSource object`

            Document referenced by URL.

            - `type: "url"`

            - `url: string`

              URL of the document to fetch.

              minLength: 1

          - `BetaManagedAgentsFileDocumentSource object`

            Document referenced by file ID.

            - `type: "file"`

            - `file_id: string`

              ID of a previously uploaded file.

              minLength: 1

        - `context: optional string or null`

          Additional context about the document for the model.

        - `title: optional string or null`

          The title of the document.

      - `BetaManagedAgentsRedactedBlock object`

        Placeholder for content withheld by Anthropic model policy.

        - `type: "redacted"`

    - `processed_at: optional string or null`

      Timestamp when the agent finished processing this message.

      format: date-time

  - `BetaManagedAgentsUserInterruptEvent object`

    An interrupt event that pauses agent execution and returns control to the user.

    - `type: "user.interrupt"`

    - `id: string`

      Unique identifier for this event.

    - `processed_at: optional string or null`

      Timestamp when the interrupt was processed.

      format: date-time

    - `session_thread_id: optional string or null`

      If absent, interrupts every non-archived thread in a multiagent session (or the primary alone in a single-agent session). If present, interrupts only the named thread.

  - `BetaManagedAgentsUserToolConfirmationEvent object`

    A tool confirmation event that approves or denies a pending tool execution.

    - `type: "user.tool_confirmation"`

    - `id: string`

      Unique identifier for this event.

    - `result: "allow" or "deny"`

      The confirmation result: 'allow' or 'deny'.

      - `"allow"`

      - `"deny"`

    - `tool_use_id: string`

      The id of the `agent.tool_use`, `agent.mcp_tool_use` or `agent.custom_tool_use` event this confirmation answers. That event has `evaluated_permission` `ask`. A `session.status_idle` [event's](https://platform.claude.com/docs/en/api/beta/sessions/events/list?sdk=http#beta_managed_agents_session_requires_action.event_ids) `stop_reason.event_ids` field can also list the id, but that event can come much later, or never.

    - `deny_message: optional string or null`

      Optional message providing context for a 'deny' decision. Only allowed when result is 'deny'.

      maxLength: 10000

    - `processed_at: optional string or null`

      Timestamp when the confirmation was processed.

      format: date-time

    - `session_thread_id: optional string or null`

      Set by the server to the subagent thread this confirmation was routed to. Omitted when it was routed to the primary thread.

  - `BetaManagedAgentsUserCustomToolResultEvent object`

    Event sent by the client providing the result of a custom tool execution.

    - `type: "user.custom_tool_result"`

    - `id: string`

      Unique identifier for this event.

    - `custom_tool_use_id: string`

      The id of the `agent.custom_tool_use` event this result corresponds to. A `session.status_idle` [event's](https://platform.claude.com/docs/en/api/beta/sessions/events/list?sdk=http#beta_managed_agents_session_requires_action.event_ids) `stop_reason.event_ids` field can also list the id, but that event can come much later, or never.

    - `content: optional array of BetaManagedAgentsTextBlock or BetaManagedAgentsImageBlock or BetaManagedAgentsDocumentBlock or BetaManagedAgentsSearchResultBlock`

      The result content returned by the tool.

      - `BetaManagedAgentsTextBlock object`

        Regular text content.

      - `BetaManagedAgentsImageBlock object`

        Image content specified directly as base64 data or as a reference via a URL.

      - `BetaManagedAgentsDocumentBlock object`

        Document content, either specified directly as base64 data, as text, or as a reference via a URL.

      - `BetaManagedAgentsSearchResultBlock object`

        A block containing a web search result.

        - `type: "search_result"`

        - `citations: BetaManagedAgentsSearchResultCitations`

          Citation settings for this search result.

          - `enabled: boolean`

            Whether citations are enabled for this search result.

        - `content: array of BetaManagedAgentsSearchResultContent`

          Array of text content blocks from the search result.

          - `type: "text"`

          - `text: string`

            The text content.

            minLength: 1

        - `source: string`

          The URL source of the search result.

          minLength: 1

        - `title: string`

          The title of the search result.

          minLength: 1

    - `is_error: optional boolean or null`

      Whether the tool execution resulted in an error.

    - `processed_at: optional string or null`

      Timestamp when this result was processed.

      format: date-time

    - `session_thread_id: optional string or null`

      Set by the server to the subagent thread this result was routed to. Omitted when it was routed to the primary thread.

  - `BetaManagedAgentsAgentCustomToolUseEvent object`

    Event emitted when the agent calls a custom tool. When `evaluated_permission` is present, act on it as soon as this event arrives, without waiting for `session.status_idle`: on `allow`, run the tool and send `user.custom_tool_result`; on `ask`, send `user.tool_confirmation`; on `deny`, do not run the tool. The session stays `running` while it has other work to do, so an idle event for this call can come much later, or never. When `evaluated_permission` is absent, no decision is shown and the server may have refused the call: run it only once a `session.status_idle` lists its id in `stop_reason.event_ids`, even if that takes a long time or never happens. In either case, the server can close a call before the client answers it, for example at an interrupt: a result for this event's id that the client did not send then appears on the thread that made the call. The call is then over: do not start the tool, stop it if it is running, and send nothing more for this id.

    - `type: "agent.custom_tool_use"`

    - `id: string`

      Unique identifier for this event.

    - `input: map[unknown]`

      Input parameters for the tool call.

    - `name: string`

      Name of the custom tool being called.

    - `processed_at: string`

      Timestamp when this tool use was processed.

      format: date-time

    - `evaluated_permission: optional BetaManagedAgentsAgentEvaluatedPermission`

      The server's permission decision for this call. allow: the call waits for the client to run the tool and send `user.custom_tool_result`. ask: the call waits for a `user.tool_confirmation` naming this event's id; if the client allows the call, it then runs the tool and sends `user.custom_tool_result` for the same id, and no new `agent.custom_tool_use` event comes for it. deny: the call is not for the client to run; the server closes it with an error result itself, and any result the client sends for this id has no effect. Can be absent, for example on events recorded before custom tools carried a permission policy. An absent value is not a decision, and the server may have refused the call: run such a call only once a `session.status_idle` lists its id in `stop_reason.event_ids`. If `evaluated_permission` is present, do not wait for an idle event.

      - `"allow"`

      - `"ask"`

      - `"deny"`

    - `evaluation: optional BetaManagedAgentsAgentToolEvaluation`

      Which resolved permission_policy produced evaluated_permission: always_allow, always_ask, or auto (with the server's per-invocation judgement). Absent when evaluated_permission is absent, and when the server refused the call before any policy applied (for example, the tool was removed from the session); such a refusal has evaluated_permission deny.

      - `BetaManagedAgentsAgentToolEvaluationAlwaysAllow object`

        The resolved permission_policy was always_allow; accompanies evaluated_permission "allow".

        - `type: "always_allow"`

      - `BetaManagedAgentsAgentToolEvaluationAlwaysAsk object`

        The resolved permission_policy was always_ask; accompanies evaluated_permission "ask".

        - `type: "always_ask"`

      - `BetaManagedAgentsAgentToolEvaluationAuto object`

        The resolved permission_policy was auto: the server judged this invocation individually.

        - `type: "auto"`

        - `evaluated_permission: BetaManagedAgentsAgentAutoEvaluatedPermission`

          The server's judgement for this invocation.

          - `BetaManagedAgentsAgentAutoEvaluatedPermissionAllow object`

            The server judged the invocation safe to execute without client approval.

            - `type: "allow"`

          - `BetaManagedAgentsAgentAutoEvaluatedPermissionAsk object`

            The server reached no judgement; the invocation is held for client approval.

            - `type: "ask"`

            - `reason_code: string`

              The judgement's grounds in registry-bound terms, for client branching and audit rather than end-user display. Open registry; currently "indeterminate" (no judgement was reached). Clients must tolerate values outside this set.

              maxLength: 64

          - `BetaManagedAgentsAgentAutoEvaluatedPermissionDeny object`

            The server judged the invocation high-risk, or reached no judgement and did not hold it for client approval (for example, because the organization is out of credits or has reached a spend limit): it is not executed, and an error tool result is appended in its place.

            - `type: "deny"`

            - `reason_code: string`

              The judgement's grounds in registry-bound terms. Open registry; currently "high_risk" (judged high-risk; the call does not run) and "indeterminate" (no judgement was reached; the call does not run). Clients must tolerate values outside this set.

              maxLength: 64

    - `session_thread_id: optional string or null`

      When set, this event was cross-posted from a subagent's thread to surface its custom tool use on the primary thread's stream. Empty on the thread's own events. Informational only: the server routes the matching `user.custom_tool_result` by `custom_tool_use_id`, so clients do not send it back.

  - `BetaManagedAgentsAgentMessageEvent object`

    An agent response event in the session conversation.

    - `type: "agent.message"`

    - `id: string`

      Unique identifier for this event.

    - `content: array of BetaManagedAgentsTextBlock or BetaManagedAgentsRedactedBlock`

      Array of text blocks comprising the agent response.

      - `BetaManagedAgentsTextBlock object`

        Regular text content.

      - `BetaManagedAgentsRedactedBlock object`

        Placeholder for content withheld by Anthropic model policy.

    - `processed_at: string`

      Timestamp when this response was generated.

      format: date-time

  - `BetaManagedAgentsAgentThinkingEvent object`

    Indicates the agent is making forward progress via extended thinking. A progress signal, not a content carrier.

    - `type: "agent.thinking"`

    - `id: string`

      Unique identifier for this event.

    - `processed_at: string`

      Timestamp when this thinking was produced.

      format: date-time

  - `BetaManagedAgentsAgentMCPToolUseEvent object`

    Event emitted when the agent invokes a tool provided by an MCP server.

    - `type: "agent.mcp_tool_use"`

    - `id: string`

      Unique identifier for this event.

    - `input: map[unknown]`

      Input parameters for the tool call.

    - `mcp_server_name: string`

      Name of the MCP server providing the tool.

    - `name: string`

      Name of the MCP tool being used.

    - `processed_at: string`

      Timestamp when this event was processed.

      format: date-time

    - `evaluated_permission: optional BetaManagedAgentsAgentEvaluatedPermission`

      The evaluated permission policy for this tool invocation.

    - `evaluation: optional BetaManagedAgentsAgentToolEvaluation`

      Which resolved permission_policy produced evaluated_permission: always_allow, always_ask, or auto (with the server's per-invocation judgement). Absent only when the server refused the call before any policy applied (for example, the named tool is not enabled in the session); such a refusal has evaluated_permission deny. An event recorded before this field existed reads as the arm its evaluated_permission implies (always_allow for allow, always_ask for ask).

    - `session_thread_id: optional string or null`

      When set, this event was cross-posted from a subagent's thread to surface its permission request on the primary thread's stream. Empty on the thread's own events. Informational only: the server routes the matching `user.tool_confirmation` by `tool_use_id`, so clients do not send it back.

  - `BetaManagedAgentsAgentMCPToolResultEvent object`

    Event representing the result of an MCP tool execution.

    - `type: "agent.mcp_tool_result"`

    - `id: string`

      Unique identifier for this event.

    - `mcp_tool_use_id: string`

      The id of the `agent.mcp_tool_use` event this result corresponds to.

    - `processed_at: string`

      Timestamp when this event was processed.

      format: date-time

    - `content: optional array of BetaManagedAgentsTextBlock or BetaManagedAgentsImageBlock or BetaManagedAgentsDocumentBlock or BetaManagedAgentsSearchResultBlock`

      The result content returned by the tool.

      - `BetaManagedAgentsTextBlock object`

        Regular text content.

      - `BetaManagedAgentsImageBlock object`

        Image content specified directly as base64 data or as a reference via a URL.

      - `BetaManagedAgentsDocumentBlock object`

        Document content, either specified directly as base64 data, as text, or as a reference via a URL.

      - `BetaManagedAgentsSearchResultBlock object`

        A block containing a web search result.

    - `is_error: optional boolean or null`

      Whether the tool execution resulted in an error.

  - `BetaManagedAgentsAgentToolUseEvent object`

    Event emitted when the agent invokes a built-in agent tool.

    - `type: "agent.tool_use"`

    - `id: string`

      Unique identifier for this event.

    - `input: map[unknown]`

      Input parameters for the tool call.

    - `name: string`

      Name of the agent tool being used.

    - `processed_at: string`

      Timestamp when this event was processed.

      format: date-time

    - `evaluated_permission: optional BetaManagedAgentsAgentEvaluatedPermission`

      The evaluated permission policy for this tool invocation.

    - `evaluation: optional BetaManagedAgentsAgentToolEvaluation`

      Which resolved permission_policy produced evaluated_permission: always_allow, always_ask, or auto (with the server's per-invocation judgement). Absent only when the server refused the call before any policy applied (for example, the named tool is not enabled in the session); such a refusal has evaluated_permission deny. An event recorded before this field existed reads as the arm its evaluated_permission implies (always_allow for allow, always_ask for ask).

    - `session_thread_id: optional string or null`

      When set, this event was cross-posted from a subagent's thread to surface its permission request on the primary thread's stream. Empty on the thread's own events. Informational only: the server routes the matching `user.tool_confirmation` or `user.tool_result` by `tool_use_id`, so clients do not send it back.

  - `BetaManagedAgentsAgentToolResultEvent object`

    Event representing the result of an agent tool execution.

    - `type: "agent.tool_result"`

    - `id: string`

      Unique identifier for this event.

    - `processed_at: string`

      Timestamp when this event was processed.

      format: date-time

    - `tool_use_id: string`

      The id of the `agent.tool_use` event this result corresponds to.

    - `content: optional array of BetaManagedAgentsTextBlock or BetaManagedAgentsImageBlock or BetaManagedAgentsDocumentBlock or BetaManagedAgentsSearchResultBlock`

      The result content returned by the tool.

      - `BetaManagedAgentsTextBlock object`

        Regular text content.

      - `BetaManagedAgentsImageBlock object`

        Image content specified directly as base64 data or as a reference via a URL.

      - `BetaManagedAgentsDocumentBlock object`

        Document content, either specified directly as base64 data, as text, or as a reference via a URL.

      - `BetaManagedAgentsSearchResultBlock object`

        A block containing a web search result.

    - `is_error: optional boolean or null`

      Whether the tool execution resulted in an error.

  - `BetaManagedAgentsAgentThreadMessageReceivedEvent object`

    Delivery event written to the target thread's input stream when an agent-to-agent message arrives.

    - `type: "agent.thread_message_received"`

    - `id: string`

      Unique identifier for this event.

    - `content: array of BetaManagedAgentsTextBlock or BetaManagedAgentsImageBlock or BetaManagedAgentsDocumentBlock or BetaManagedAgentsRedactedBlock`

      Message content blocks.

      - `BetaManagedAgentsTextBlock object`

        Regular text content.

      - `BetaManagedAgentsImageBlock object`

        Image content specified directly as base64 data or as a reference via a URL.

      - `BetaManagedAgentsDocumentBlock object`

        Document content, either specified directly as base64 data, as text, or as a reference via a URL.

      - `BetaManagedAgentsRedactedBlock object`

        Placeholder for content withheld by Anthropic model policy.

    - `from_session_thread_id: string`

      Public `sthr_` ID of the thread that sent the message.

    - `processed_at: string`

      Timestamp when the message was received.

      format: date-time

    - `from_agent_name: optional string or null`

      Name of the callable agent this message came from. Absent when received from the primary agent.

  - `BetaManagedAgentsAgentThreadMessageSentEvent object`

    Observability event emitted to the sender's output stream when an agent-to-agent message is sent.

    - `type: "agent.thread_message_sent"`

    - `id: string`

      Unique identifier for this event.

    - `content: array of BetaManagedAgentsTextBlock or BetaManagedAgentsImageBlock or BetaManagedAgentsDocumentBlock or BetaManagedAgentsRedactedBlock`

      Message content blocks.

      - `BetaManagedAgentsTextBlock object`

        Regular text content.

      - `BetaManagedAgentsImageBlock object`

        Image content specified directly as base64 data or as a reference via a URL.

      - `BetaManagedAgentsDocumentBlock object`

        Document content, either specified directly as base64 data, as text, or as a reference via a URL.

      - `BetaManagedAgentsRedactedBlock object`

        Placeholder for content withheld by Anthropic model policy.

    - `processed_at: string`

      Timestamp when the message was sent.

      format: date-time

    - `to_session_thread_id: string`

      Public `sthr_` ID of the thread the message was sent to.

    - `to_agent_name: optional string or null`

      Name of the callable agent this message was sent to. Absent when sent to the primary agent.

  - `BetaManagedAgentsAgentThreadContextCompactedEvent object`

    Indicates that context compaction (summarization) occurred during the session.

    - `type: "agent.thread_context_compacted"`

    - `id: string`

      Unique identifier for this event.

    - `processed_at: string`

      Timestamp when compaction was processed.

      format: date-time

  - `BetaManagedAgentsSessionErrorEvent object`

    An error event indicating a problem occurred during session execution.

    - `type: "session.error"`

    - `id: string`

      Unique identifier for this event.

    - `error: BetaManagedAgentsUnknownErrorObject or BetaManagedAgentsModelOverloadedErrorObject or BetaManagedAgentsModelRateLimitedErrorObject or 17 more`

      - `BetaManagedAgentsUnknownErrorObject object`

        An unknown or unexpected error occurred during session execution. A fallback variant; clients that don't recognize a new error code can match on `retry_status` and `message` alone.

        - `type: "unknown_error"`

        - `message: string`

          Human-readable error description.

        - `retry_status: BetaManagedAgentsRetryStatusRetrying or BetaManagedAgentsRetryStatusExhausted or BetaManagedAgentsRetryStatusTerminal`

          What the client should do next.

          - `BetaManagedAgentsRetryStatusRetrying object`

            The server is retrying automatically. Client should wait; the same error type may fire again as retrying, then once as exhausted when the retry budget runs out.

            - `type: "retrying"`

          - `BetaManagedAgentsRetryStatusExhausted object`

            This turn is dead and the session returns to idle. Client may send a new prompt. User messages that the agent has not yet read stay queued for a later turn. If the session has `async_tools` enabled, it can stay `running` with no time limit. The client can send a new prompt before it goes idle, which can end open tool calls. It can also go idle with `requires_action` if a tool call still waits on the client.

            - `type: "exhausted"`

          - `BetaManagedAgentsRetryStatusTerminal object`

            The session encountered a terminal error and will transition to `terminated` state.

            - `type: "terminal"`

      - `BetaManagedAgentsModelOverloadedErrorObject object`

        The model is currently overloaded. Emitted after automatic retries are exhausted.

        - `type: "model_overloaded_error"`

        - `message: string`

          Human-readable error description.

        - `retry_status: BetaManagedAgentsRetryStatusRetrying or BetaManagedAgentsRetryStatusExhausted or BetaManagedAgentsRetryStatusTerminal`

          What the client should do next.

          - `BetaManagedAgentsRetryStatusRetrying object`

            The server is retrying automatically. Client should wait; the same error type may fire again as retrying, then once as exhausted when the retry budget runs out.

          - `BetaManagedAgentsRetryStatusExhausted object`

            This turn is dead and the session returns to idle. Client may send a new prompt. User messages that the agent has not yet read stay queued for a later turn. If the session has `async_tools` enabled, it can stay `running` with no time limit. The client can send a new prompt before it goes idle, which can end open tool calls. It can also go idle with `requires_action` if a tool call still waits on the client.

          - `BetaManagedAgentsRetryStatusTerminal object`

            The session encountered a terminal error and will transition to `terminated` state.

      - `BetaManagedAgentsModelRateLimitedErrorObject object`

        The model request was rate-limited.

        - `type: "model_rate_limited_error"`

        - `message: string`

          Human-readable error description.

        - `retry_status: BetaManagedAgentsRetryStatusRetrying or BetaManagedAgentsRetryStatusExhausted or BetaManagedAgentsRetryStatusTerminal`

          What the client should do next.

          - `BetaManagedAgentsRetryStatusRetrying object`

            The server is retrying automatically. Client should wait; the same error type may fire again as retrying, then once as exhausted when the retry budget runs out.

          - `BetaManagedAgentsRetryStatusExhausted object`

            This turn is dead and the session returns to idle. Client may send a new prompt. User messages that the agent has not yet read stay queued for a later turn. If the session has `async_tools` enabled, it can stay `running` with no time limit. The client can send a new prompt before it goes idle, which can end open tool calls. It can also go idle with `requires_action` if a tool call still waits on the client.

          - `BetaManagedAgentsRetryStatusTerminal object`

            The session encountered a terminal error and will transition to `terminated` state.

      - `BetaManagedAgentsModelRequestFailedErrorObject object`

        A model request failed for a reason other than overload or rate-limiting.

        - `type: "model_request_failed_error"`

        - `message: string`

          Human-readable error description.

        - `retry_status: BetaManagedAgentsRetryStatusRetrying or BetaManagedAgentsRetryStatusExhausted or BetaManagedAgentsRetryStatusTerminal`

          What the client should do next.

          - `BetaManagedAgentsRetryStatusRetrying object`

            The server is retrying automatically. Client should wait; the same error type may fire again as retrying, then once as exhausted when the retry budget runs out.

          - `BetaManagedAgentsRetryStatusExhausted object`

            This turn is dead and the session returns to idle. Client may send a new prompt. User messages that the agent has not yet read stay queued for a later turn. If the session has `async_tools` enabled, it can stay `running` with no time limit. The client can send a new prompt before it goes idle, which can end open tool calls. It can also go idle with `requires_action` if a tool call still waits on the client.

          - `BetaManagedAgentsRetryStatusTerminal object`

            The session encountered a terminal error and will transition to `terminated` state.

      - `BetaManagedAgentsMCPConnectionFailedErrorObject object`

        Failed to connect to an MCP server.

        - `type: "mcp_connection_failed_error"`

        - `mcp_server_name: string`

          Name of the MCP server that failed to connect.

        - `message: string`

          Human-readable error description.

        - `retry_status: BetaManagedAgentsRetryStatusRetrying or BetaManagedAgentsRetryStatusExhausted or BetaManagedAgentsRetryStatusTerminal`

          What the client should do next.

          - `BetaManagedAgentsRetryStatusRetrying object`

            The server is retrying automatically. Client should wait; the same error type may fire again as retrying, then once as exhausted when the retry budget runs out.

          - `BetaManagedAgentsRetryStatusExhausted object`

            This turn is dead and the session returns to idle. Client may send a new prompt. User messages that the agent has not yet read stay queued for a later turn. If the session has `async_tools` enabled, it can stay `running` with no time limit. The client can send a new prompt before it goes idle, which can end open tool calls. It can also go idle with `requires_action` if a tool call still waits on the client.

          - `BetaManagedAgentsRetryStatusTerminal object`

            The session encountered a terminal error and will transition to `terminated` state.

      - `BetaManagedAgentsMCPAuthenticationFailedErrorObject object`

        Authentication to an MCP server failed.

        - `type: "mcp_authentication_failed_error"`

        - `mcp_server_name: string`

          Name of the MCP server that failed authentication.

        - `message: string`

          Human-readable error description.

        - `retry_status: BetaManagedAgentsRetryStatusRetrying or BetaManagedAgentsRetryStatusExhausted or BetaManagedAgentsRetryStatusTerminal`

          What the client should do next.

          - `BetaManagedAgentsRetryStatusRetrying object`

            The server is retrying automatically. Client should wait; the same error type may fire again as retrying, then once as exhausted when the retry budget runs out.

          - `BetaManagedAgentsRetryStatusExhausted object`

            This turn is dead and the session returns to idle. Client may send a new prompt. User messages that the agent has not yet read stay queued for a later turn. If the session has `async_tools` enabled, it can stay `running` with no time limit. The client can send a new prompt before it goes idle, which can end open tool calls. It can also go idle with `requires_action` if a tool call still waits on the client.

          - `BetaManagedAgentsRetryStatusTerminal object`

            The session encountered a terminal error and will transition to `terminated` state.

      - `BetaManagedAgentsBillingErrorObject object`

        The caller's organization or workspace cannot make model requests — out of credits or spend limit reached. Retrying with the same credentials will not succeed; the caller must resolve the billing state.

        - `type: "billing_error"`

        - `message: string`

          Human-readable error description.

        - `retry_status: BetaManagedAgentsRetryStatusRetrying or BetaManagedAgentsRetryStatusExhausted or BetaManagedAgentsRetryStatusTerminal`

          What the client should do next.

          - `BetaManagedAgentsRetryStatusRetrying object`

            The server is retrying automatically. Client should wait; the same error type may fire again as retrying, then once as exhausted when the retry budget runs out.

          - `BetaManagedAgentsRetryStatusExhausted object`

            This turn is dead and the session returns to idle. Client may send a new prompt. User messages that the agent has not yet read stay queued for a later turn. If the session has `async_tools` enabled, it can stay `running` with no time limit. The client can send a new prompt before it goes idle, which can end open tool calls. It can also go idle with `requires_action` if a tool call still waits on the client.

          - `BetaManagedAgentsRetryStatusTerminal object`

            The session encountered a terminal error and will transition to `terminated` state.

      - `BetaManagedAgentsCredentialHostUnreachableErrorObject object`

        An `environment_variable` credential's `auth.networking.allowed_hosts` includes a host the environment's network policy does not permit.

        - `type: "credential_host_unreachable_error"`

        - `credential_id: string`

          ID of the affected credential.

        - `message: string`

          Human-readable error description.

        - `retry_status: BetaManagedAgentsRetryStatusRetrying or BetaManagedAgentsRetryStatusExhausted or BetaManagedAgentsRetryStatusTerminal`

          What the client should do next.

          - `BetaManagedAgentsRetryStatusRetrying object`

            The server is retrying automatically. Client should wait; the same error type may fire again as retrying, then once as exhausted when the retry budget runs out.

          - `BetaManagedAgentsRetryStatusExhausted object`

            This turn is dead and the session returns to idle. Client may send a new prompt. User messages that the agent has not yet read stay queued for a later turn. If the session has `async_tools` enabled, it can stay `running` with no time limit. The client can send a new prompt before it goes idle, which can end open tool calls. It can also go idle with `requires_action` if a tool call still waits on the client.

          - `BetaManagedAgentsRetryStatusTerminal object`

            The session encountered a terminal error and will transition to `terminated` state.

        - `vault_id: string`

          ID of the vault containing the affected credential.

      - `BetaManagedAgentsToolUseLimitReachedErrorObject object`

        The turn stopped at one of two limits on tool use, not because a request failed. One limit is on tool-use rounds (one model response that calls tools, plus running those tools, is one round). The other is on model responses in a row that each request a single tool call and are cut off by the model's output or context limit before the call is complete. None of those calls runs. `message` states the limit that applied. The thread goes idle with `stop_reason: retries_exhausted` (a child thread then terminates); the next `user.message` starts a new turn. If the session has `async_tools` enabled, the thread can stay `running` first. It can also go idle with `requires_action`, without terminating, if a tool call still waits on the client.

        - `type: "tool_use_limit_reached_error"`

        - `message: string`

          Human-readable error description.

        - `retry_status: BetaManagedAgentsRetryStatusRetrying or BetaManagedAgentsRetryStatusExhausted or BetaManagedAgentsRetryStatusTerminal`

          What the client should do next.

          - `BetaManagedAgentsRetryStatusRetrying object`

            The server is retrying automatically. Client should wait; the same error type may fire again as retrying, then once as exhausted when the retry budget runs out.

          - `BetaManagedAgentsRetryStatusExhausted object`

            This turn is dead and the session returns to idle. Client may send a new prompt. User messages that the agent has not yet read stay queued for a later turn. If the session has `async_tools` enabled, it can stay `running` with no time limit. The client can send a new prompt before it goes idle, which can end open tool calls. It can also go idle with `requires_action` if a tool call still waits on the client.

          - `BetaManagedAgentsRetryStatusTerminal object`

            The session encountered a terminal error and will transition to `terminated` state.

      - `BetaManagedAgentsCompactionLimitReachedErrorObject object`

        The turn stopped because the context was compacted the maximum number of times in a row without the model producing a message or a tool call, not because a request failed. The thread goes idle with `stop_reason: retries_exhausted` (a child thread then terminates); the next `user.message` starts a new turn. If the session has `async_tools` enabled, the thread can stay `running` first. It can also go idle with `requires_action`, without terminating, if a tool call still waits on the client.

        - `type: "compaction_limit_reached_error"`

        - `message: string`

          Human-readable error description.

        - `retry_status: BetaManagedAgentsRetryStatusRetrying or BetaManagedAgentsRetryStatusExhausted or BetaManagedAgentsRetryStatusTerminal`

          What the client should do next.

          - `BetaManagedAgentsRetryStatusRetrying object`

            The server is retrying automatically. Client should wait; the same error type may fire again as retrying, then once as exhausted when the retry budget runs out.

          - `BetaManagedAgentsRetryStatusExhausted object`

            This turn is dead and the session returns to idle. Client may send a new prompt. User messages that the agent has not yet read stay queued for a later turn. If the session has `async_tools` enabled, it can stay `running` with no time limit. The client can send a new prompt before it goes idle, which can end open tool calls. It can also go idle with `requires_action` if a tool call still waits on the client.

          - `BetaManagedAgentsRetryStatusTerminal object`

            The session encountered a terminal error and will transition to `terminated` state.

      - `BetaManagedAgentsRepositoryAuthenticationErrorObject object`

        The repository host rejected the credentials, or required credentials and received none.

        - `type: "repository_authentication_error"`

        - `message: string`

          Human-readable error description.

        - `repository_url: string or null`

          URL of the repository that could not be cloned. Null when it could not be identified.

        - `retry_status: BetaManagedAgentsRetryStatusRetrying or BetaManagedAgentsRetryStatusExhausted or BetaManagedAgentsRetryStatusTerminal`

          What the client should do next. Always `retrying`: the session keeps running without the repository.

          - `BetaManagedAgentsRetryStatusRetrying object`

            The server is retrying automatically. Client should wait; the same error type may fire again as retrying, then once as exhausted when the retry budget runs out.

          - `BetaManagedAgentsRetryStatusExhausted object`

            This turn is dead and the session returns to idle. Client may send a new prompt. User messages that the agent has not yet read stay queued for a later turn. If the session has `async_tools` enabled, it can stay `running` with no time limit. The client can send a new prompt before it goes idle, which can end open tool calls. It can also go idle with `requires_action` if a tool call still waits on the client.

          - `BetaManagedAgentsRetryStatusTerminal object`

            The session encountered a terminal error and will transition to `terminated` state.

      - `BetaManagedAgentsRepositoryForbiddenErrorObject object`

        The repository host refused access to the repository.

        - `type: "repository_forbidden_error"`

        - `message: string`

          Human-readable error description.

        - `repository_url: string or null`

          URL of the repository that could not be cloned. Null when it could not be identified.

        - `retry_status: BetaManagedAgentsRetryStatusRetrying or BetaManagedAgentsRetryStatusExhausted or BetaManagedAgentsRetryStatusTerminal`

          What the client should do next. Always `retrying`: the session keeps running without the repository.

          - `BetaManagedAgentsRetryStatusRetrying object`

            The server is retrying automatically. Client should wait; the same error type may fire again as retrying, then once as exhausted when the retry budget runs out.

          - `BetaManagedAgentsRetryStatusExhausted object`

            This turn is dead and the session returns to idle. Client may send a new prompt. User messages that the agent has not yet read stay queued for a later turn. If the session has `async_tools` enabled, it can stay `running` with no time limit. The client can send a new prompt before it goes idle, which can end open tool calls. It can also go idle with `requires_action` if a tool call still waits on the client.

          - `BetaManagedAgentsRetryStatusTerminal object`

            The session encountered a terminal error and will transition to `terminated` state.

      - `BetaManagedAgentsRepositoryNotFoundErrorObject object`

        The repository host reported the repository as not found.

        - `type: "repository_not_found_error"`

        - `message: string`

          Human-readable error description.

        - `repository_url: string or null`

          URL of the repository that could not be cloned. Null when it could not be identified.

        - `retry_status: BetaManagedAgentsRetryStatusRetrying or BetaManagedAgentsRetryStatusExhausted or BetaManagedAgentsRetryStatusTerminal`

          What the client should do next. Always `retrying`: the session keeps running without the repository.

          - `BetaManagedAgentsRetryStatusRetrying object`

            The server is retrying automatically. Client should wait; the same error type may fire again as retrying, then once as exhausted when the retry budget runs out.

          - `BetaManagedAgentsRetryStatusExhausted object`

            This turn is dead and the session returns to idle. Client may send a new prompt. User messages that the agent has not yet read stay queued for a later turn. If the session has `async_tools` enabled, it can stay `running` with no time limit. The client can send a new prompt before it goes idle, which can end open tool calls. It can also go idle with `requires_action` if a tool call still waits on the client.

          - `BetaManagedAgentsRetryStatusTerminal object`

            The session encountered a terminal error and will transition to `terminated` state.

      - `BetaManagedAgentsRepositoryCheckoutErrorObject object`

        The requested branch or commit does not exist in the repository.

        - `type: "repository_checkout_error"`

        - `message: string`

          Human-readable error description.

        - `repository_url: string or null`

          URL of the repository that could not be cloned. Null when it could not be identified.

        - `retry_status: BetaManagedAgentsRetryStatusRetrying or BetaManagedAgentsRetryStatusExhausted or BetaManagedAgentsRetryStatusTerminal`

          What the client should do next. Always `retrying`: the session keeps running without the repository.

          - `BetaManagedAgentsRetryStatusRetrying object`

            The server is retrying automatically. Client should wait; the same error type may fire again as retrying, then once as exhausted when the retry budget runs out.

          - `BetaManagedAgentsRetryStatusExhausted object`

            This turn is dead and the session returns to idle. Client may send a new prompt. User messages that the agent has not yet read stay queued for a later turn. If the session has `async_tools` enabled, it can stay `running` with no time limit. The client can send a new prompt before it goes idle, which can end open tool calls. It can also go idle with `requires_action` if a tool call still waits on the client.

          - `BetaManagedAgentsRetryStatusTerminal object`

            The session encountered a terminal error and will transition to `terminated` state.

      - `BetaManagedAgentsRepositoryCloneErrorObject object`

        The repository could not be cloned.

        - `type: "repository_clone_error"`

        - `message: string`

          Human-readable error description.

        - `repository_url: string or null`

          URL of the repository that could not be cloned. Null when it could not be identified.

        - `retry_status: BetaManagedAgentsRetryStatusRetrying or BetaManagedAgentsRetryStatusExhausted or BetaManagedAgentsRetryStatusTerminal`

          What the client should do next. Always `retrying`: the session keeps running without the repository.

          - `BetaManagedAgentsRetryStatusRetrying object`

            The server is retrying automatically. Client should wait; the same error type may fire again as retrying, then once as exhausted when the retry budget runs out.

          - `BetaManagedAgentsRetryStatusExhausted object`

            This turn is dead and the session returns to idle. Client may send a new prompt. User messages that the agent has not yet read stay queued for a later turn. If the session has `async_tools` enabled, it can stay `running` with no time limit. The client can send a new prompt before it goes idle, which can end open tool calls. It can also go idle with `requires_action` if a tool call still waits on the client.

          - `BetaManagedAgentsRetryStatusTerminal object`

            The session encountered a terminal error and will transition to `terminated` state.

      - `BetaManagedAgentsMediaDownloadFailedErrorObject object`

        The agent went on without an image or document, because its URL could not be downloaded.

        - `type: "media_download_failed_error"`

        - `content_index: number or null`

          The block's zero-based position in that event's `content`. Null when the position is not known.

          format: int32

        - `event_id: string or null`

          The `id` of the event whose `content` holds the block. Null when the event is not known.

        - `message: string`

          Human-readable error description.

        - `retry_status: BetaManagedAgentsRetryStatusRetrying or BetaManagedAgentsRetryStatusExhausted or BetaManagedAgentsRetryStatusTerminal`

          What the client should do next. Always `retrying`: the session keeps running without the content block.

          - `BetaManagedAgentsRetryStatusRetrying object`

            The server is retrying automatically. Client should wait; the same error type may fire again as retrying, then once as exhausted when the retry budget runs out.

          - `BetaManagedAgentsRetryStatusExhausted object`

            This turn is dead and the session returns to idle. Client may send a new prompt. User messages that the agent has not yet read stay queued for a later turn. If the session has `async_tools` enabled, it can stay `running` with no time limit. The client can send a new prompt before it goes idle, which can end open tool calls. It can also go idle with `requires_action` if a tool call still waits on the client.

          - `BetaManagedAgentsRetryStatusTerminal object`

            The session encountered a terminal error and will transition to `terminated` state.

      - `BetaManagedAgentsMediaProcessingFailedErrorObject object`

        The agent went on without an image or document, because its content could not be read.

        - `type: "media_processing_failed_error"`

        - `content_index: number or null`

          The block's zero-based position in that event's `content`. Null when the position is not known.

          format: int32

        - `event_id: string or null`

          The `id` of the event whose `content` holds the block. Null when the event is not known.

        - `message: string`

          Human-readable error description.

        - `retry_status: BetaManagedAgentsRetryStatusRetrying or BetaManagedAgentsRetryStatusExhausted or BetaManagedAgentsRetryStatusTerminal`

          What the client should do next. Always `retrying`: the session keeps running without the content block.

          - `BetaManagedAgentsRetryStatusRetrying object`

            The server is retrying automatically. Client should wait; the same error type may fire again as retrying, then once as exhausted when the retry budget runs out.

          - `BetaManagedAgentsRetryStatusExhausted object`

            This turn is dead and the session returns to idle. Client may send a new prompt. User messages that the agent has not yet read stay queued for a later turn. If the session has `async_tools` enabled, it can stay `running` with no time limit. The client can send a new prompt before it goes idle, which can end open tool calls. It can also go idle with `requires_action` if a tool call still waits on the client.

          - `BetaManagedAgentsRetryStatusTerminal object`

            The session encountered a terminal error and will transition to `terminated` state.

      - `BetaManagedAgentsImageDimensionsTooLargeErrorObject object`

        The agent went on without an image, because its width or height is over the limit. The limit is lower on a model request with many images.

        - `type: "image_dimensions_too_large_error"`

        - `content_index: number or null`

          The block's zero-based position in that event's `content`. Null when the position is not known.

          format: int32

        - `event_id: string or null`

          The `id` of the event whose `content` holds the block. Null when the event is not known.

        - `message: string`

          Human-readable error description.

        - `retry_status: BetaManagedAgentsRetryStatusRetrying or BetaManagedAgentsRetryStatusExhausted or BetaManagedAgentsRetryStatusTerminal`

          What the client should do next. Always `retrying`: the session keeps running without the content block.

          - `BetaManagedAgentsRetryStatusRetrying object`

            The server is retrying automatically. Client should wait; the same error type may fire again as retrying, then once as exhausted when the retry budget runs out.

          - `BetaManagedAgentsRetryStatusExhausted object`

            This turn is dead and the session returns to idle. Client may send a new prompt. User messages that the agent has not yet read stay queued for a later turn. If the session has `async_tools` enabled, it can stay `running` with no time limit. The client can send a new prompt before it goes idle, which can end open tool calls. It can also go idle with `requires_action` if a tool call still waits on the client.

          - `BetaManagedAgentsRetryStatusTerminal object`

            The session encountered a terminal error and will transition to `terminated` state.

      - `BetaManagedAgentsFileNotFoundErrorObject object`

        The agent went on without an image or document, because its File no longer exists or the session cannot access it.

        - `type: "file_not_found_error"`

        - `content_index: number or null`

          The block's zero-based position in that event's `content`. Null when the position is not known.

          format: int32

        - `event_id: string or null`

          The `id` of the event whose `content` holds the block. Null when the event is not known.

        - `message: string`

          Human-readable error description.

        - `retry_status: BetaManagedAgentsRetryStatusRetrying or BetaManagedAgentsRetryStatusExhausted or BetaManagedAgentsRetryStatusTerminal`

          What the client should do next. Always `retrying`: the session keeps running without the content block.

          - `BetaManagedAgentsRetryStatusRetrying object`

            The server is retrying automatically. Client should wait; the same error type may fire again as retrying, then once as exhausted when the retry budget runs out.

          - `BetaManagedAgentsRetryStatusExhausted object`

            This turn is dead and the session returns to idle. Client may send a new prompt. User messages that the agent has not yet read stay queued for a later turn. If the session has `async_tools` enabled, it can stay `running` with no time limit. The client can send a new prompt before it goes idle, which can end open tool calls. It can also go idle with `requires_action` if a tool call still waits on the client.

          - `BetaManagedAgentsRetryStatusTerminal object`

            The session encountered a terminal error and will transition to `terminated` state.

      - `BetaManagedAgentsMediaRejectedErrorObject object`

        The agent went on without an image or document, because a model request was rejected for a cause that has no type of its own. The image or document may be fine.

        - `type: "media_rejected_error"`

        - `content_index: number or null`

          The block's zero-based position in that event's `content`. Null when the position is not known.

          format: int32

        - `event_id: string or null`

          The `id` of the event whose `content` holds the block. Null when the event is not known.

        - `message: string`

          Human-readable error description.

        - `retry_status: BetaManagedAgentsRetryStatusRetrying or BetaManagedAgentsRetryStatusExhausted or BetaManagedAgentsRetryStatusTerminal`

          What the client should do next. Always `retrying`: the session keeps running without the content block.

          - `BetaManagedAgentsRetryStatusRetrying object`

            The server is retrying automatically. Client should wait; the same error type may fire again as retrying, then once as exhausted when the retry budget runs out.

          - `BetaManagedAgentsRetryStatusExhausted object`

            This turn is dead and the session returns to idle. Client may send a new prompt. User messages that the agent has not yet read stay queued for a later turn. If the session has `async_tools` enabled, it can stay `running` with no time limit. The client can send a new prompt before it goes idle, which can end open tool calls. It can also go idle with `requires_action` if a tool call still waits on the client.

          - `BetaManagedAgentsRetryStatusTerminal object`

            The session encountered a terminal error and will transition to `terminated` state.

    - `processed_at: string`

      Timestamp when the error occurred.

      format: date-time

  - `BetaManagedAgentsSessionStatusRescheduledEvent object`

    Indicates the session is recovering from an error state and is rescheduled for execution.

    - `type: "session.status_rescheduled"`

    - `id: string`

      Unique identifier for this event.

    - `processed_at: string`

      Timestamp of status change.

      format: date-time

  - `BetaManagedAgentsSessionStatusRunningEvent object`

    Indicates the session is actively running and the agent is working.

    - `type: "session.status_running"`

    - `id: string`

      Unique identifier for this event.

    - `processed_at: string`

      Timestamp of status change.

      format: date-time

  - `BetaManagedAgentsSessionStatusIdleEvent object`

    Indicates the agent has paused and is awaiting user input.

    - `type: "session.status_idle"`

    - `id: string`

      Unique identifier for this event.

    - `processed_at: string`

      Timestamp of status change.

      format: date-time

    - `stop_details: BetaManagedAgentsSessionRefusalStopDetails or null`

      Structured information about why the session stopped. `null` when there is nothing more to report.

      - `type: "refusal"`

      - `category: "cyber" or "bio" or "frontier_llm" or 3 more or null`

        The policy category that triggered the refusal, or `null` when there is no named category. New values can be added over time.

        - `"cyber"`

        - `"bio"`

        - `"frontier_llm"`

        - `"reasoning_extraction"`

        - `"general_harms"`

        - `"cryptanalysis"`

      - `explanation: string or null`

        Human-readable explanation of the refusal, or `null` when none is available. The wording can change, so do not parse it.

    - `stop_reason: BetaManagedAgentsSessionEndTurn or BetaManagedAgentsSessionRequiresAction or BetaManagedAgentsSessionRetriesExhausted or 2 more`

      - `BetaManagedAgentsSessionEndTurn object`

        The agent completed its turn naturally and is ready for the next user message.

        - `type: "end_turn"`

      - `BetaManagedAgentsSessionRequiresAction object`

        The agent is idle waiting on one or more blocking user-input events (tool confirmation, custom tool result, etc.). Resolving all of them transitions the session back to running. If the session has `async_tools` enabled, it can also go back to running after some of them are resolved, after an accepted `user.message`, or with no input from the client.

        - `type: "requires_action"`

        - `event_ids: array of string`

          The ids of events the agent is blocked on. Resolving fewer than all re-emits `session.status_idle` with the remainder. If the session has `async_tools` enabled, it can go to `running` first, and the next idle event can list other ids. Several idle events can list the same id, so execute each call only once.

      - `BetaManagedAgentsSessionRetriesExhausted object`

        The turn ended because repeated errors exhausted the retry budget or an error escalated to `retry_status: 'exhausted'`.

        - `type: "retries_exhausted"`

      - `BetaManagedAgentsSessionBudgetReached object`

        The agent stopped because the session's tracked list cost reached its budget, or because its usage includes a model with no list price (which the budget cannot measure). Raise the budget to continue — or, if raising is rejected because a model has no list price, remove the budget.

        - `type: "budget_reached"`

      - `BetaManagedAgentsSessionRefusal object`

        The turn ended because the model's response was refused, for example by a safety classifier.

        - `type: "refusal"`

  - `BetaManagedAgentsSessionStatusTerminatedEvent object`

    Indicates the session has terminated, either due to an error or completion.

    - `type: "session.status_terminated"`

    - `id: string`

      Unique identifier for this event.

    - `processed_at: string`

      Timestamp of status change.

      format: date-time

  - `BetaManagedAgentsSessionThreadCreatedEvent object`

    Emitted when a child thread is created. Written to the parent thread's output stream so clients observing the session see child creation.

    - `type: "session.thread_created"`

    - `id: string`

      Unique identifier for this event.

    - `agent_name: string`

      Name of the callable agent the thread runs.

    - `processed_at: string`

      Timestamp when the thread was created.

      format: date-time

    - `session_thread_id: string`

      Public `sthr_` ID of the newly created thread.

    - `workflow_run_id: string or null`

      Identifier of the workflow run that created the thread, or `null` for any other thread.

  - `BetaManagedAgentsSpanOutcomeEvaluationStartEvent object`

    Emitted when an outcome evaluation cycle begins.

    - `type: "span.outcome_evaluation_start"`

    - `id: string`

      Unique identifier for this event.

    - `iteration: number`

      0-indexed revision cycle. 0 is the first evaluation; 1 is the re-evaluation after the first revision; etc.

      format: int32

    - `outcome_id: string`

      The `outc_` ID of the outcome being evaluated.

    - `processed_at: string`

      Timestamp when outcome evaluation started.

      format: date-time

  - `BetaManagedAgentsSpanOutcomeEvaluationEndEvent object`

    Emitted when an outcome evaluation cycle completes. Carries the verdict and aggregate token usage. A verdict of `needs_revision` means another evaluation cycle follows; `satisfied`, `max_iterations_reached`, `failed`, or `interrupted` are terminal — no further evaluation cycles follow.

    - `type: "span.outcome_evaluation_end"`

    - `id: string`

      Unique identifier for this event.

    - `explanation: string`

      Human-readable explanation of the verdict. For `needs_revision`, describes which criteria failed and why.

    - `iteration: number`

      0-indexed revision cycle, matching the corresponding `span.outcome_evaluation_start`.

      format: int32

    - `outcome_evaluation_start_id: string`

      The id of the corresponding `span.outcome_evaluation_start` event.

    - `outcome_id: string`

      The `outc_` ID of the outcome being evaluated.

    - `processed_at: string`

      Timestamp when outcome evaluation ended.

      format: date-time

    - `result: string`

      Evaluation verdict. 'satisfied': criteria met, session goes idle. 'needs_revision': criteria not met, another revision cycle follows. 'max_iterations_reached': evaluation budget exhausted with criteria still unmet — one final acknowledgment turn follows before the session goes idle, but no further evaluation runs. 'failed': grader determined the rubric does not apply to the deliverables. 'interrupted': user sent an interrupt while evaluation was in progress.

    - `usage: BetaManagedAgentsSpanModelUsage`

      Aggregate token usage for this evaluation cycle. Sums across all grader model requests within the cycle.

      - `cache_creation_input_tokens: number`

        Tokens used to create prompt cache in this request.

        format: int32

      - `cache_read_input_tokens: number`

        Tokens read from prompt cache in this request.

        format: int32

      - `input_tokens: number`

        Input tokens consumed by this request.

        format: int32

      - `output_tokens: number`

        Output tokens generated by this request.

        format: int32

      - `speed: optional "standard" or "fast" or null`

        Inference speed tier this request actually ran at. Mirrors `usage.speed` on /v1/messages. Only present when the fast-mode beta is active.

        - `"standard"`

        - `"fast"`

  - `BetaManagedAgentsSpanModelRequestStartEvent object`

    Emitted when a model request is initiated by the agent.

    - `type: "span.model_request_start"`

    - `id: string`

      Unique identifier for this event.

    - `processed_at: string`

      Timestamp when the model request started.

      format: date-time

  - `BetaManagedAgentsSpanModelRequestEndEvent object`

    Emitted when a model request completes.

    - `type: "span.model_request_end"`

    - `id: string`

      Unique identifier for this event.

    - `is_error: boolean or null`

      Whether the model request resulted in an error.

    - `model_request_start_id: string`

      The id of the corresponding `span.model_request_start` event.

    - `model_usage: BetaManagedAgentsSpanModelUsage`

      Token usage for this model request.

    - `processed_at: string`

      Timestamp when the model request completed.

      format: date-time

  - `BetaManagedAgentsSpanOutcomeEvaluationOngoingEvent object`

    Periodic heartbeat emitted while an outcome evaluation cycle is in progress. Distinguishes 'evaluation is actively running' from 'evaluation is stuck' between the corresponding `span.outcome_evaluation_start` and `span.outcome_evaluation_end` events.

    - `type: "span.outcome_evaluation_ongoing"`

    - `id: string`

      Unique identifier for this event.

    - `iteration: number`

      0-indexed revision cycle, matching the corresponding `span.outcome_evaluation_start`.

      format: int32

    - `outcome_id: string`

      The `outc_` ID of the outcome being evaluated.

    - `processed_at: string`

      Timestamp when this heartbeat was emitted.

      format: date-time

  - `BetaManagedAgentsUserDefineOutcomeEvent object`

    Echo of a `user.define_outcome` input event. Carries the server-generated `outcome_id` that subsequent `span.outcome_evaluation_*` events reference.

    - `type: "user.define_outcome"`

    - `id: string`

      Unique identifier for this event.

    - `description: string`

      What the agent should produce. Copied from the input event.

    - `max_iterations: number or null`

      Evaluate-then-revise cycles before giving up. Default 3, max 20.

      format: int32

    - `outcome_id: string`

      Server-generated `outc_` ID for this outcome. Referenced by `span.outcome_evaluation_*` events and the session's `outcome_evaluations` list.

    - `processed_at: string`

      Timestamp when the outcome was accepted.

      format: date-time

    - `rubric: BetaManagedAgentsFileRubric or BetaManagedAgentsTextRubric`

      How to grade the outcome. File rubrics are currently resolved to their text content; clients should handle both variants.

      - `BetaManagedAgentsFileRubric object`

        Rubric referenced by a file uploaded via the Files API.

        - `type: "file"`

        - `file_id: string`

          ID of the rubric file.

      - `BetaManagedAgentsTextRubric object`

        Rubric content provided inline as text.

        - `type: "text"`

        - `content: string`

          Rubric content. Plain text or markdown — the grader treats it as freeform text.

  - `BetaManagedAgentsSessionDeletedEvent object`

    Emitted when a session has been deleted. Terminates any active event stream — no further events will be emitted for this session.

    - `type: "session.deleted"`

    - `id: string`

      Unique identifier for this event.

    - `processed_at: string`

      Timestamp when the session was deleted.

      format: date-time

  - `BetaManagedAgentsSessionThreadStatusRunningEvent object`

    A session thread has begun executing. Emitted on the thread's own stream and cross-posted to the primary stream for child threads.

    - `type: "session.thread_status_running"`

    - `id: string`

      Unique identifier for this event.

    - `agent_name: string`

      Name of the agent the thread runs.

    - `processed_at: string`

      Timestamp of the status transition.

      format: date-time

    - `session_thread_id: string`

      Public sthr_ ID of the thread that started running.

  - `BetaManagedAgentsSessionThreadStatusIdleEvent object`

    A session thread has yielded and is awaiting input. Emitted on the thread's own stream and cross-posted to the primary stream for child threads.

    - `type: "session.thread_status_idle"`

    - `id: string`

      Unique identifier for this event.

    - `agent_name: string`

      Name of the agent the thread runs.

    - `processed_at: string`

      Timestamp of the status transition.

      format: date-time

    - `session_thread_id: string`

      Public sthr_ ID of the thread that went idle.

    - `stop_details: BetaManagedAgentsSessionRefusalStopDetails or null`

      Structured information about why the thread stopped. `null` when there is nothing more to report.

    - `stop_reason: BetaManagedAgentsSessionEndTurn or BetaManagedAgentsSessionRequiresAction or BetaManagedAgentsSessionRetriesExhausted or 2 more`

      - `BetaManagedAgentsSessionEndTurn object`

        The agent completed its turn naturally and is ready for the next user message.

      - `BetaManagedAgentsSessionRequiresAction object`

        The agent is idle waiting on one or more blocking user-input events (tool confirmation, custom tool result, etc.). Resolving all of them transitions the session back to running. If the session has `async_tools` enabled, it can also go back to running after some of them are resolved, after an accepted `user.message`, or with no input from the client.

      - `BetaManagedAgentsSessionRetriesExhausted object`

        The turn ended because repeated errors exhausted the retry budget or an error escalated to `retry_status: 'exhausted'`.

      - `BetaManagedAgentsSessionBudgetReached object`

        The agent stopped because the session's tracked list cost reached its budget, or because its usage includes a model with no list price (which the budget cannot measure). Raise the budget to continue — or, if raising is rejected because a model has no list price, remove the budget.

      - `BetaManagedAgentsSessionRefusal object`

        The turn ended because the model's response was refused, for example by a safety classifier.

  - `BetaManagedAgentsSessionThreadStatusTerminatedEvent object`

    A session thread has terminated and will accept no further input. Emitted on the thread's own stream and cross-posted to the primary stream for child threads.

    - `type: "session.thread_status_terminated"`

    - `id: string`

      Unique identifier for this event.

    - `agent_name: string`

      Name of the agent the thread runs.

    - `processed_at: string`

      Timestamp of the status transition.

      format: date-time

    - `session_thread_id: string`

      Public sthr_ ID of the thread that terminated.

  - `BetaManagedAgentsUserToolResultEvent object`

    Event sent by the client providing the result of an agent-toolset tool execution. Only valid on `self_hosted` environments, where sandbox-routed tools are executed by the client rather than the server.

    - `type: "user.tool_result"`

    - `id: string`

      Unique identifier for this event.

    - `tool_use_id: string`

      The id of the `agent.tool_use` event this result corresponds to, which can be found in the last `session.status_idle` [event's](https://platform.claude.com/docs/en/api/beta/sessions/events/list?sdk=http#beta_managed_agents_session_requires_action.event_ids) `stop_reason.event_ids` field. If the session has `async_tools` enabled, the session may never enter the idle state, so watch for `agent.tool_use` events and not session status. Run a call only if its `evaluated_permission` is `allow`, or after a `user.tool_confirmation` allows it.

    - `content: optional array of BetaManagedAgentsTextBlock or BetaManagedAgentsImageBlock or BetaManagedAgentsDocumentBlock or BetaManagedAgentsSearchResultBlock`

      The result content returned by the tool.

      - `BetaManagedAgentsTextBlock object`

        Regular text content.

      - `BetaManagedAgentsImageBlock object`

        Image content specified directly as base64 data or as a reference via a URL.

      - `BetaManagedAgentsDocumentBlock object`

        Document content, either specified directly as base64 data, as text, or as a reference via a URL.

      - `BetaManagedAgentsSearchResultBlock object`

        A block containing a web search result.

    - `is_error: optional boolean or null`

      Whether the tool execution resulted in an error.

    - `processed_at: optional string or null`

      Timestamp when this result was processed.

      format: date-time

    - `session_thread_id: optional string or null`

      Set by the server to the subagent thread this result was routed to. Omitted when it was routed to the primary thread.

  - `BetaManagedAgentsSessionThreadStatusRescheduledEvent object`

    A session thread hit a transient error and is retrying automatically. Emitted on the thread's own stream and cross-posted to the primary stream for child threads.

    - `type: "session.thread_status_rescheduled"`

    - `id: string`

      Unique identifier for this event.

    - `agent_name: string`

      Name of the agent the thread runs.

    - `processed_at: string`

      Timestamp of the status transition.

      format: date-time

    - `session_thread_id: string`

      Public sthr_ ID of the thread that is retrying.

  - `BetaManagedAgentsSessionUpdatedEvent object`

    Emitted when an UpdateSession request changed at least one field. Carries only the fields that changed; absent fields were not part of the update. The new configuration applies from the next turn.

    - `type: "session.updated"`

    - `id: string`

      Unique identifier for this event.

    - `processed_at: string`

      Timestamp when the update was applied.

      format: date-time

    - `agent: optional BetaManagedAgentsSessionAgent or null`

      The session's effective agent configuration after the update. Present only when the update changed `agent` (tools or mcp_servers); when present it is the full materialised snapshot, not a diff.

      - `type: "agent"`

      - `id: string`

      - `description: string or null`

      - `execution_identity: BetaManagedAgentsExecutionIdentity`

        Execution principal snapshotted from the agent at session creation. Always present; `{"type": "service_account"}` when runs carry no customer-named principal.

        - `BetaManagedAgentsAWSRoleExecutionIdentity object`

          An AWS IAM role principal as returned in API responses.

          - `type: "aws_role"`

          - `role_arn: string`

            The IAM role's ARN.

        - `BetaManagedAgentsServiceAccountExecutionIdentity object`

          The Anthropic-managed service account as returned in API responses.

          - `type: "service_account"`

      - `mcp_servers: array of BetaManagedAgentsMCPServerURLDefinition`

        - `type: "url"`

        - `name: string`

        - `url: string`

      - `model: BetaManagedAgentsModelConfig`

        Model identifier and configuration.

        - `id: BetaManagedAgentsModel`

          The model that will power your agent.

          See [models](https://docs.anthropic.com/en/docs/models-overview) for additional details and options.

          - `"claude-opus-5-6"`

            Powerful intelligence for coding, knowledge work, and long-running agents

          - `"claude-sonnet-5-6"`

            Efficient model for coding and agents

          - `"claude-fable-5-2"`

            Built for the most ambitious work in coding, enterprise workflows, and the sciences

          - `"claude-haiku-5-5"`

            Fastest model for high-volume, real-time tasks

          - `"claude-sonnet-5-5"`

            Efficient model for coding and agents

          - `"claude-opus-5-5"`

            Powerful intelligence for coding, knowledge work, and long-running agents

          - `"claude-fable-5-1"`

            Frontier intelligence for ambitious tasks across coding, scientific discovery, and enterprise workflows

          - `"claude-sonnet-5"`

            Efficient model for coding and agents

          - `"claude-fable-5"`

            Next generation of intelligence for the hardest knowledge work and coding problems

          - `"claude-opus-5"`

            Powerful intelligence for long-running agents and coding

          - `"claude-opus-4-8"`

            Powerful intelligence for long-running agents and coding

          - `"claude-opus-4-7"`

            Powerful intelligence for long-running agents and coding

          - `"claude-opus-4-6"`

            Powerful intelligence for long-running agents and coding

          - `"claude-sonnet-4-6"`

            Best combination of speed and intelligence

          - `"claude-haiku-4-5"`

          - `"claude-haiku-4-5-20251001"`

          - `"claude-opus-4-5"`

            **Deprecated**: Will reach end-of-life on January 22, 2027. Please migrate to claude-opus-5-5. Visit https://docs.anthropic.com/en/docs/resources/model-deprecations for more information.

            Powerful intelligence for long-running agents and coding

          - `"claude-opus-4-5-20251101"`

            **Deprecated**: Will reach end-of-life on January 22, 2027. Please migrate to claude-opus-5-5. Visit https://docs.anthropic.com/en/docs/resources/model-deprecations for more information.

            Powerful intelligence for long-running agents and coding

          - `string`

        - `effort: optional BetaManagedAgentsEffortLow or BetaManagedAgentsEffortMedium or BetaManagedAgentsEffortHigh or 2 more`

          How hard Claude works on each inference call. One of `low`, `medium`, `high`, `xhigh`, `max`. Always present; resolved to the per-model default at save time when not supplied.

          - `BetaManagedAgentsEffortLow object`

            Low effort. Favors latency over reasoning depth.

            - `type: "low"`

          - `BetaManagedAgentsEffortMedium object`

            Medium effort. Balances latency and reasoning depth.

            - `type: "medium"`

          - `BetaManagedAgentsEffortHigh object`

            High effort. Favors reasoning depth.

            - `type: "high"`

          - `BetaManagedAgentsEffortXHigh object`

            Extra-high effort. Not all models accept this level.

            - `type: "xhigh"`

          - `BetaManagedAgentsEffortMax object`

            Maximum effort. Favors reasoning depth over latency.

            - `type: "max"`

        - `inference_geo: optional string`

          Geographic region for model inference. When unset, requests fall through to the workspace's default_inference_geo.

        - `speed: optional "standard" or "fast"`

          Inference speed mode. `fast` provides significantly faster output token generation at premium pricing. Defaults to `standard`. Not all models support `fast`; invalid combinations are rejected at create time.

          - `"standard"`

          - `"fast"`

      - `multiagent: BetaManagedAgentsSessionMultiagent or null`

        Resolved multiagent orchestration configuration. Null when the agent is single-threaded.

        - `BetaManagedAgentsSessionMultiagentCoordinator object`

          Resolved coordinator topology with full agent definitions for each roster member.

          - `type: "coordinator"`

          - `agents: array of BetaManagedAgentsSessionThreadAgent or BetaManagedAgentsAdvisor`

            Full `agent` definitions the coordinator may spawn as session threads.

            - `BetaManagedAgentsSessionThreadAgent object`

              Resolved `agent` definition for a single `session_thread`. Snapshot of the agent at thread creation time. The multiagent roster is not repeated here; read it from `Session.agent`.

              - `type: "agent"`

              - `id: string`

              - `description: string or null`

              - `execution_identity: BetaManagedAgentsExecutionIdentity`

                Execution principal snapshotted from the agent at session creation. Always present; `{"type": "service_account"}` when runs carry no customer-named principal.

              - `mcp_servers: array of BetaManagedAgentsMCPServerURLDefinition`

                - `type: "url"`

                - `name: string`

                - `url: string`

              - `model: BetaManagedAgentsModelConfig`

                Model identifier and configuration.

              - `name: string`

              - `skills: array of BetaManagedAgentsAnthropicSkill or BetaManagedAgentsCustomSkill`

                - `BetaManagedAgentsAnthropicSkill object`

                  A resolved Anthropic-managed skill.

                  - `type: "anthropic"`

                  - `skill_id: string`

                  - `version: string`

                - `BetaManagedAgentsCustomSkill object`

                  A resolved user-created custom skill.

                  - `type: "custom"`

                  - `skill_id: string`

                  - `version: string`

              - `system: string or null`

              - `tools: array of BetaManagedAgentsAgentToolset20260401 or BetaManagedAgentsMCPToolset or BetaManagedAgentsCustomTool`

                - `BetaManagedAgentsAgentToolset20260401 object`

                  - `type: "agent_toolset_20260401"`

                  - `configs: array of BetaManagedAgentsAgentToolConfig`

                    - `BetaManagedAgentsBashToolConfig object`

                      Configuration for the bash tool.

                      - `type: "bash"`

                      - `enabled: boolean`

                      - `name: "bash"`

                      - `permission_policy: BetaManagedAgentsAlwaysAllowPolicy or BetaManagedAgentsAlwaysAskPolicy or BetaManagedAgentsAutoPolicy`

                        Permission policy for tool execution.

                        - `BetaManagedAgentsAlwaysAllowPolicy object`

                          Tool calls are automatically approved without user confirmation.

                          - `type: "always_allow"`

                        - `BetaManagedAgentsAlwaysAskPolicy object`

                          Tool calls require user confirmation before execution.

                          - `type: "always_ask"`

                        - `BetaManagedAgentsAutoPolicy object`

                          The server decides each tool call individually: it judges, from the tool, its input, and the session content so far, whether the call is safe to execute or high-risk, and evaluates it to allow when judged safe and to deny when judged high-risk. A call the server cannot reach a judgement on evaluates to ask, or for some causes to deny, for example when the organization is out of credits or has reached a spend limit.

                          - `type: "auto"`

                    - `BetaManagedAgentsEditToolConfig object`

                      Configuration for the edit tool.

                      - `type: "edit"`

                      - `enabled: boolean`

                      - `name: "edit"`

                      - `permission_policy: BetaManagedAgentsAlwaysAllowPolicy or BetaManagedAgentsAlwaysAskPolicy or BetaManagedAgentsAutoPolicy`

                        Permission policy for tool execution.

                        - `BetaManagedAgentsAlwaysAllowPolicy object`

                          Tool calls are automatically approved without user confirmation.

                        - `BetaManagedAgentsAlwaysAskPolicy object`

                          Tool calls require user confirmation before execution.

                        - `BetaManagedAgentsAutoPolicy object`

                          The server decides each tool call individually: it judges, from the tool, its input, and the session content so far, whether the call is safe to execute or high-risk, and evaluates it to allow when judged safe and to deny when judged high-risk. A call the server cannot reach a judgement on evaluates to ask, or for some causes to deny, for example when the organization is out of credits or has reached a spend limit.

                    - `BetaManagedAgentsReadToolConfig object`

                      Configuration for the read tool.

                      - `type: "read"`

                      - `enabled: boolean`

                      - `name: "read"`

                      - `permission_policy: BetaManagedAgentsAlwaysAllowPolicy or BetaManagedAgentsAlwaysAskPolicy or BetaManagedAgentsAutoPolicy`

                        Permission policy for tool execution.

                        - `BetaManagedAgentsAlwaysAllowPolicy object`

                          Tool calls are automatically approved without user confirmation.

                        - `BetaManagedAgentsAlwaysAskPolicy object`

                          Tool calls require user confirmation before execution.

                        - `BetaManagedAgentsAutoPolicy object`

                          The server decides each tool call individually: it judges, from the tool, its input, and the session content so far, whether the call is safe to execute or high-risk, and evaluates it to allow when judged safe and to deny when judged high-risk. A call the server cannot reach a judgement on evaluates to ask, or for some causes to deny, for example when the organization is out of credits or has reached a spend limit.

                    - `BetaManagedAgentsWriteToolConfig object`

                      Configuration for the write tool.

                      - `type: "write"`

                      - `enabled: boolean`

                      - `name: "write"`

                      - `permission_policy: BetaManagedAgentsAlwaysAllowPolicy or BetaManagedAgentsAlwaysAskPolicy or BetaManagedAgentsAutoPolicy`

                        Permission policy for tool execution.

                        - `BetaManagedAgentsAlwaysAllowPolicy object`

                          Tool calls are automatically approved without user confirmation.

                        - `BetaManagedAgentsAlwaysAskPolicy object`

                          Tool calls require user confirmation before execution.

                        - `BetaManagedAgentsAutoPolicy object`

                          The server decides each tool call individually: it judges, from the tool, its input, and the session content so far, whether the call is safe to execute or high-risk, and evaluates it to allow when judged safe and to deny when judged high-risk. A call the server cannot reach a judgement on evaluates to ask, or for some causes to deny, for example when the organization is out of credits or has reached a spend limit.

                    - `BetaManagedAgentsGlobToolConfig object`

                      Configuration for the glob tool.

                      - `type: "glob"`

                      - `enabled: boolean`

                      - `name: "glob"`

                      - `permission_policy: BetaManagedAgentsAlwaysAllowPolicy or BetaManagedAgentsAlwaysAskPolicy or BetaManagedAgentsAutoPolicy`

                        Permission policy for tool execution.

                        - `BetaManagedAgentsAlwaysAllowPolicy object`

                          Tool calls are automatically approved without user confirmation.

                        - `BetaManagedAgentsAlwaysAskPolicy object`

                          Tool calls require user confirmation before execution.

                        - `BetaManagedAgentsAutoPolicy object`

                          The server decides each tool call individually: it judges, from the tool, its input, and the session content so far, whether the call is safe to execute or high-risk, and evaluates it to allow when judged safe and to deny when judged high-risk. A call the server cannot reach a judgement on evaluates to ask, or for some causes to deny, for example when the organization is out of credits or has reached a spend limit.

                    - `BetaManagedAgentsGrepToolConfig object`

                      Configuration for the grep tool.

                      - `type: "grep"`

                      - `enabled: boolean`

                      - `name: "grep"`

                      - `permission_policy: BetaManagedAgentsAlwaysAllowPolicy or BetaManagedAgentsAlwaysAskPolicy or BetaManagedAgentsAutoPolicy`

                        Permission policy for tool execution.

                        - `BetaManagedAgentsAlwaysAllowPolicy object`

                          Tool calls are automatically approved without user confirmation.

                        - `BetaManagedAgentsAlwaysAskPolicy object`

                          Tool calls require user confirmation before execution.

                        - `BetaManagedAgentsAutoPolicy object`

                          The server decides each tool call individually: it judges, from the tool, its input, and the session content so far, whether the call is safe to execute or high-risk, and evaluates it to allow when judged safe and to deny when judged high-risk. A call the server cannot reach a judgement on evaluates to ask, or for some causes to deny, for example when the organization is out of credits or has reached a spend limit.

                    - `BetaManagedAgentsWebFetchToolConfig object`

                      Configuration for the web_fetch tool.

                      - `type: "web_fetch"`

                      - `enabled: boolean`

                      - `name: "web_fetch"`

                      - `permission_policy: BetaManagedAgentsAlwaysAllowPolicy or BetaManagedAgentsAlwaysAskPolicy or BetaManagedAgentsAutoPolicy`

                        Permission policy for tool execution.

                        - `BetaManagedAgentsAlwaysAllowPolicy object`

                          Tool calls are automatically approved without user confirmation.

                        - `BetaManagedAgentsAlwaysAskPolicy object`

                          Tool calls require user confirmation before execution.

                        - `BetaManagedAgentsAutoPolicy object`

                          The server decides each tool call individually: it judges, from the tool, its input, and the session content so far, whether the call is safe to execute or high-risk, and evaluates it to allow when judged safe and to deny when judged high-risk. A call the server cannot reach a judgement on evaluates to ask, or for some causes to deny, for example when the organization is out of credits or has reached a spend limit.

                      - `url_sources: BetaManagedAgentsWebFetchURLSources or null`

                        Which sources contribute URLs the tool may fetch, always in the object form. Null when not set, which allows every source.

                        - `client_tool_results: BetaManagedAgentsWebFetchURLSourceToolFilter or null`

                          Which custom tools' results contribute URLs that may be fetched. Null when not set, which allows every custom tool's results.

                          - `BetaManagedAgentsWebFetchURLSourceAll object`

                            Every URL from this source may be fetched. This is the default.

                            - `type: "all"`

                          - `BetaManagedAgentsWebFetchURLSourceNone object`

                            This source contributes no URLs that may be fetched.

                            - `type: "none"`

                          - `BetaManagedAgentsWebFetchURLSourceOnly object`

                            Only the named tools' results contribute URLs that may be fetched.

                            - `type: "only"`

                            - `tools: array of BetaManagedAgentsWebFetchURLSourceToolReference`

                              The tools whose results contribute. Between 1 and 128 entries, each with a different name. An empty list is rejected; use "none" to allow no tool's results.

                              - `type: "tool_reference"`

                                Must be "tool_reference".

                              - `name: string`

                                Name of the tool. Compared exactly, so upper and lower case letters are different.

                                minLength: 1, maxLength: 128

                          - `BetaManagedAgentsWebFetchURLSourceExcept object`

                            Every tool's results contribute URLs that may be fetched, except the named tools' results.

                            - `type: "except"`

                            - `tools: array of BetaManagedAgentsWebFetchURLSourceToolReference`

                              The tools whose results do not contribute. Between 1 and 128 entries, each with a different name. An empty list is rejected; use "all" to leave out no tool's results.

                              - `type: "tool_reference"`

                                Must be "tool_reference".

                              - `name: string`

                                Name of the tool. Compared exactly, so upper and lower case letters are different.

                                minLength: 1, maxLength: 128

                        - `server_tool_results: BetaManagedAgentsWebFetchURLSourceToolFilter or null`

                          Which of the web_search and web_fetch tools' results contribute URLs that may be fetched. Null when not set, which allows both.

                        - `user_input: BetaManagedAgentsWebFetchURLSourceUserInput or null`

                          Whether URLs in the text of user messages may be fetched. Null when not set, which allows them.

                          - `BetaManagedAgentsWebFetchURLSourceAll object`

                            Every URL from this source may be fetched. This is the default.

                          - `BetaManagedAgentsWebFetchURLSourceNone object`

                            This source contributes no URLs that may be fetched.

                      - `allowed_domains: optional array of string`

                      - `blocked_domains: optional array of string`

                      - `max_content_tokens: optional number or null`

                        format: int32

                    - `BetaManagedAgentsWebSearchToolConfig object`

                      Configuration for the web_search tool.

                      - `type: "web_search"`

                      - `enabled: boolean`

                      - `name: "web_search"`

                      - `permission_policy: BetaManagedAgentsAlwaysAllowPolicy or BetaManagedAgentsAlwaysAskPolicy or BetaManagedAgentsAutoPolicy`

                        Permission policy for tool execution.

                        - `BetaManagedAgentsAlwaysAllowPolicy object`

                          Tool calls are automatically approved without user confirmation.

                        - `BetaManagedAgentsAlwaysAskPolicy object`

                          Tool calls require user confirmation before execution.

                        - `BetaManagedAgentsAutoPolicy object`

                          The server decides each tool call individually: it judges, from the tool, its input, and the session content so far, whether the call is safe to execute or high-risk, and evaluates it to allow when judged safe and to deny when judged high-risk. A call the server cannot reach a judgement on evaluates to ask, or for some causes to deny, for example when the organization is out of credits or has reached a spend limit.

                      - `allowed_domains: optional array of string`

                      - `blocked_domains: optional array of string`

                      - `user_location: optional BetaManagedAgentsUserLocation or null`

                        Approximate user location for search result localization.

                        - `type: "approximate"`

                          Location precision. Only "approximate" is supported.

                        - `city: optional string or null`

                          City name.

                          minLength: 1, maxLength: 255

                        - `country: optional string or null`

                          Two-letter ISO 3166-1 country code, uppercase.

                          pattern: ^[A-Z]{2}$

                        - `region: optional string or null`

                          Region or state name.

                          minLength: 1, maxLength: 255

                        - `timezone: optional string or null`

                          IANA timezone identifier, e.g. "America/Los_Angeles".

                          minLength: 1, maxLength: 255

                  - `default_config: BetaManagedAgentsAgentToolsetDefaultConfig`

                    Resolved default configuration for agent tools.

                    - `enabled: boolean`

                    - `permission_policy: BetaManagedAgentsAlwaysAllowPolicy or BetaManagedAgentsAlwaysAskPolicy or BetaManagedAgentsAutoPolicy`

                      Permission policy for tool execution.

                      - `BetaManagedAgentsAlwaysAllowPolicy object`

                        Tool calls are automatically approved without user confirmation.

                      - `BetaManagedAgentsAlwaysAskPolicy object`

                        Tool calls require user confirmation before execution.

                      - `BetaManagedAgentsAutoPolicy object`

                        The server decides each tool call individually: it judges, from the tool, its input, and the session content so far, whether the call is safe to execute or high-risk, and evaluates it to allow when judged safe and to deny when judged high-risk. A call the server cannot reach a judgement on evaluates to ask, or for some causes to deny, for example when the organization is out of credits or has reached a spend limit.

                - `BetaManagedAgentsMCPToolset object`

                  - `type: "mcp_toolset"`

                  - `configs: array of BetaManagedAgentsMCPToolConfig`

                    - `enabled: boolean`

                    - `name: string`

                    - `permission_policy: BetaManagedAgentsAlwaysAllowPolicy or BetaManagedAgentsAlwaysAskPolicy or BetaManagedAgentsAutoPolicy`

                      Permission policy for tool execution.

                      - `BetaManagedAgentsAlwaysAllowPolicy object`

                        Tool calls are automatically approved without user confirmation.

                      - `BetaManagedAgentsAlwaysAskPolicy object`

                        Tool calls require user confirmation before execution.

                      - `BetaManagedAgentsAutoPolicy object`

                        The server decides each tool call individually: it judges, from the tool, its input, and the session content so far, whether the call is safe to execute or high-risk, and evaluates it to allow when judged safe and to deny when judged high-risk. A call the server cannot reach a judgement on evaluates to ask, or for some causes to deny, for example when the organization is out of credits or has reached a spend limit.

                  - `default_config: BetaManagedAgentsMCPToolsetDefaultConfig`

                    Resolved default configuration for all tools from an MCP server.

                    - `enabled: boolean`

                    - `permission_policy: BetaManagedAgentsAlwaysAllowPolicy or BetaManagedAgentsAlwaysAskPolicy or BetaManagedAgentsAutoPolicy`

                      Permission policy for tool execution.

                      - `BetaManagedAgentsAlwaysAllowPolicy object`

                        Tool calls are automatically approved without user confirmation.

                      - `BetaManagedAgentsAlwaysAskPolicy object`

                        Tool calls require user confirmation before execution.

                      - `BetaManagedAgentsAutoPolicy object`

                        The server decides each tool call individually: it judges, from the tool, its input, and the session content so far, whether the call is safe to execute or high-risk, and evaluates it to allow when judged safe and to deny when judged high-risk. A call the server cannot reach a judgement on evaluates to ask, or for some causes to deny, for example when the organization is out of credits or has reached a spend limit.

                  - `mcp_server_name: string`

                - `BetaManagedAgentsCustomTool object`

                  A custom tool as returned in API responses.

                  - `type: "custom"`

                  - `description: string`

                  - `input_schema: BetaManagedAgentsCustomToolInputSchema`

                    JSON Schema for custom tool input parameters.

                    - `type: "object"`

                    - `properties: optional map[unknown] or null`

                    - `required: optional array of string or null`

                  - `name: string`

                  - `permission_policy: optional BetaManagedAgentsAlwaysAllowPolicy or BetaManagedAgentsAlwaysAskPolicy or BetaManagedAgentsAutoPolicy`

                    Permission policy for this tool. Can be absent when none was set, which means always_allow.

                    - `BetaManagedAgentsAlwaysAllowPolicy object`

                      Tool calls are automatically approved without user confirmation.

                    - `BetaManagedAgentsAlwaysAskPolicy object`

                      Tool calls require user confirmation before execution.

                    - `BetaManagedAgentsAutoPolicy object`

                      The server decides each tool call individually: it judges, from the tool, its input, and the session content so far, whether the call is safe to execute or high-risk, and evaluates it to allow when judged safe and to deny when judged high-risk. A call the server cannot reach a judgement on evaluates to ask, or for some causes to deny, for example when the organization is out of credits or has reached a spend limit.

              - `version: number`

                format: int32

            - `BetaManagedAgentsAdvisor object`

              Platform advisor roster entry: a model the session's primary thread may consult mid-turn.

              - `type: "advisor"`

              - `model: string`

                The advisor model id.

        - `BetaManagedAgentsSessionMultiagent20261001 object`

          Resolved multiagent configuration with three members, as copied to the `session` at creation.

          - `type: "multiagent_20261001"`

          - `advisor: BetaManagedAgentsMultiagentAdvisor`

            Whether the session's primary thread can consult an advisor model.

            - `BetaManagedAgentsMultiagentAdvisorEnabled object`

              The session's primary thread can consult `model` mid-turn.

              - `type: "enabled"`

              - `model: string`

                The advisor model id.

            - `BetaManagedAgentsMultiagentAdvisorDisabled object`

              The agent has no advisor.

              - `type: "disabled"`

          - `subagents: BetaManagedAgentsSessionMultiagentSubagents`

            Whether the agent can spawn session threads.

            - `BetaManagedAgentsSessionMultiagentSubagentsEnabled object`

              The agent can spawn session threads.

              - `type: "enabled"`

              - `inline_agents: BetaManagedAgentsMultiagentInlineAgents`

                Whether the agent can define inline agents, which are not saved, when it spawns session threads.

                - `BetaManagedAgentsMultiagentInlineAgentsEnabled object`

                  The agent can define inline agents.

                  - `type: "enabled"`

                - `BetaManagedAgentsMultiagentInlineAgentsDisabled object`

                  The agent cannot define inline agents.

                  - `type: "disabled"`

              - `predefined_agents: array of BetaManagedAgentsSessionThreadAgent`

                Full `agent` definitions of the predefined agents, which are saved agents that this agent can spawn as session threads.

                - `type: "agent"`

                - `id: string`

                - `description: string or null`

                - `execution_identity: BetaManagedAgentsExecutionIdentity`

                  Execution principal snapshotted from the agent at session creation. Always present; `{"type": "service_account"}` when runs carry no customer-named principal.

                - `mcp_servers: array of BetaManagedAgentsMCPServerURLDefinition`

                - `model: BetaManagedAgentsModelConfig`

                  Model identifier and configuration.

                - `name: string`

                - `skills: array of BetaManagedAgentsAnthropicSkill or BetaManagedAgentsCustomSkill`

                - `system: string or null`

                - `tools: array of BetaManagedAgentsAgentToolset20260401 or BetaManagedAgentsMCPToolset or BetaManagedAgentsCustomTool`

                - `version: number`

                  format: int32

            - `BetaManagedAgentsMultiagentSubagentsDisabled object`

              The agent cannot spawn session threads.

              - `type: "disabled"`

          - `workflows: BetaManagedAgentsSessionMultiagentWorkflows`

            Whether the agent can start workflow runs.

            - `BetaManagedAgentsSessionMultiagentWorkflowsEnabled object`

              The agent can start workflow runs.

              - `type: "enabled"`

              - `inline_agents: BetaManagedAgentsMultiagentInlineAgents`

                Whether a run's plan can define inline agents, which are not saved.

              - `predefined_agents: array of BetaManagedAgentsSessionThreadAgent`

                Full `agent` definitions of the predefined agents, which are saved agents that a run's plan can use.

                - `type: "agent"`

                - `id: string`

                - `description: string or null`

                - `execution_identity: BetaManagedAgentsExecutionIdentity`

                  Execution principal snapshotted from the agent at session creation. Always present; `{"type": "service_account"}` when runs carry no customer-named principal.

                - `mcp_servers: array of BetaManagedAgentsMCPServerURLDefinition`

                - `model: BetaManagedAgentsModelConfig`

                  Model identifier and configuration.

                - `name: string`

                - `skills: array of BetaManagedAgentsAnthropicSkill or BetaManagedAgentsCustomSkill`

                - `system: string or null`

                - `tools: array of BetaManagedAgentsAgentToolset20260401 or BetaManagedAgentsMCPToolset or BetaManagedAgentsCustomTool`

                - `version: number`

                  format: int32

            - `BetaManagedAgentsMultiagentWorkflowsDisabled object`

              The agent cannot start workflow runs.

              - `type: "disabled"`

      - `name: string`

      - `skills: array of BetaManagedAgentsAnthropicSkill or BetaManagedAgentsCustomSkill`

        - `BetaManagedAgentsAnthropicSkill object`

          A resolved Anthropic-managed skill.

        - `BetaManagedAgentsCustomSkill object`

          A resolved user-created custom skill.

      - `system: string or null`

      - `tools: array of BetaManagedAgentsAgentToolset20260401 or BetaManagedAgentsMCPToolset or BetaManagedAgentsCustomTool`

        - `BetaManagedAgentsAgentToolset20260401 object`

        - `BetaManagedAgentsMCPToolset object`

        - `BetaManagedAgentsCustomTool object`

          A custom tool as returned in API responses.

      - `version: number`

        format: int32

    - `budget: optional BetaManagedAgentsBudgetLimit or null`

      The session's budget after the update: the new budget when set or replaced, or null when the update removed it. Present only when the update changed the budget.

      - `type: "limit"`

      - `max_list_cost: BetaMonetaryAmount`

        Maximum list cost the session may accrue. List price is used regardless of any negotiated discount, so the cap fires at or before the actual charge.

        - `amount: string`

          Amount in minor units of the currency, as an integer decimal string with no leading zeros: "2500" is $25.00 and "50" is fifty cents. A string rather than a number so no float rounding is ever applied.

          maxLength: 19, pattern: ^(0|[1-9]\d*)$

        - `currency: BetaCurrency`

          Uppercase ISO-4217 currency code. `USD` is the only currency currently supported; the accepted set is closed and grows only when a new currency is priced.

    - `metadata: optional map[string]`

      The session's full metadata bag after the update. Present when the update set non-empty metadata; absent when metadata was unchanged or cleared to empty.

    - `title: optional string or null`

      The session's new title. Present only when the update changed it.

  - `BetaManagedAgentsSystemMessageEvent object`

    A mid-conversation system message event. Carries system-role content that is appended to the session as a `role: "system"` turn.

    - `type: "system.message"`

    - `id: string`

      Unique identifier for this event.

    - `content: array of BetaManagedAgentsSystemContentBlock`

      System content blocks. Text-only.

      - `type: "text"`

      - `text: string`

        The text content.

        minLength: 1

    - `processed_at: optional string or null`

      Timestamp when this system message was processed.

      format: date-time

  - `BetaManagedAgentsSessionUsageEvent object`

    Periodic snapshot of the session's cumulative usage and tracked list cost.

    - `type: "session.usage"`

    - `id: string`

      Unique identifier for this event.

    - `processed_at: string`

      Timestamp when the snapshot was taken.

      format: date-time

    - `usage: BetaManagedAgentsSessionUsageSnapshot`

      The session's cumulative usage at the snapshot time.

      - `active_seconds: optional number`

        Cumulative time in seconds during which the session had at least one thread in running status. Overlapping activity from concurrent threads is counted once. This is the duration the session's runtime cost is priced on.

        format: double

      - `cache_creation: optional BetaManagedAgentsCacheCreationUsage`

        Tokens used to create prompt cache entries, broken down by cache TTL.

        - `ephemeral_1h_input_tokens: optional number`

          Tokens used to create 1-hour ephemeral cache entries.

          format: int64

        - `ephemeral_5m_input_tokens: optional number`

          Tokens used to create 5-minute ephemeral cache entries.

          format: int64

      - `cache_read_input_tokens: optional number`

        Total tokens read from prompt cache.

        format: int64

      - `input_tokens: optional number`

        Total input tokens consumed across all turns.

        format: int64

      - `list_cost: optional BetaMonetaryAmount`

        Cumulative list cost of the session across all turns, priced at public list rates.

      - `output_tokens: optional number`

        Total output tokens generated across all turns.

        format: int64

      - `server_tool_use: optional BetaManagedAgentsServerToolUsage`

        Cumulative server-executed tool usage across all turns.

        - `web_fetch_requests: optional number`

          Number of server-executed web fetch requests.

          format: int32

        - `web_search_requests: optional number`

          Number of server-executed web search requests.

          format: int32

    - `budget: optional BetaManagedAgentsBudgetLimit or null`

      The session's configured budget at the snapshot time, or null when the session has no budget.

  - `BetaManagedAgentsWorkflowRunCreatedEvent object`

    A workflow run was created. A workflow run is background work that the session's agent starts. Emitted once per run, before the run's other `workflow_run.*` events.

    - `type: "workflow_run.created"`

    - `id: string`

      Unique identifier for this event.

    - `description: string or null`

      Description that the agent gave the run, passed on as written, or `null` if it gave none.

    - `name: string`

      Name that the agent gave the run, passed on as written, or a name that the server assigned.

    - `phases: array of BetaManagedAgentsWorkflowRunPhase`

      The phases that the run's plan declares, in the plan's order. Can be empty.

      - `id: string`

        Unique identifier for the phase.

      - `description: string or null`

        Description that the agent gave the phase, passed on as written, or `null` if it gave none.

      - `name: string`

        Name that the agent gave the phase, passed on as written.

    - `processed_at: string`

      Timestamp when this event was processed.

      format: date-time

    - `workflow_run_id: string`

      Identifier of the run. The same value is on all of the run's `workflow_run.*` events.

  - `BetaManagedAgentsWorkflowRunStatusEndedEvent object`

    A workflow run ended. Emitted once per run, as the last of the run's `workflow_run.*` events.

    - `type: "workflow_run.status_ended"`

    - `id: string`

      Unique identifier for this event.

    - `processed_at: string`

      Timestamp when this event was processed.

      format: date-time

    - `result: BetaManagedAgentsWorkflowRunResult`

      How the run ended.

      - `BetaManagedAgentsWorkflowRunResultCompleted object`

        The run's plan, a program that the agent wrote, finished. This does not say whether the work succeeded.

        - `type: "completed"`

      - `BetaManagedAgentsWorkflowRunResultErrorObject object`

        The run failed or reached its time limit.

        - `type: "error"`

        - `error: BetaManagedAgentsWorkflowRunErrorObject`

          Why the run did not finish.

          - `BetaManagedAgentsTimeoutWorkflowRunErrorObject object`

            The run reached its time limit.

            - `type: "timeout_error"`

            - `message: string`

              Short explanation written by the server. It never contains content from the run or its agents.

          - `BetaManagedAgentsProgramWorkflowRunErrorObject object`

            The plan, a program that the agent wrote, failed, or the server refused it.

            - `type: "program_error"`

            - `message: string`

              Short explanation written by the server. It never contains content from the run or its agents.

          - `BetaManagedAgentsUnknownWorkflowRunErrorObject object`

            A failure that has no type of its own.

            - `type: "unknown_error"`

            - `message: string`

              Short explanation written by the server. It never contains content from the run or its agents.

          - `BetaManagedAgentsThreadLimitWorkflowRunErrorObject object`

            The run exceeded the limit on the number of threads that a run can create.

            - `type: "thread_limit_error"`

            - `message: string`

              Short explanation written by the server. It never contains content from the run or its agents.

          - `BetaManagedAgentsMaxWorkflowRunsWorkflowRunErrorObject object`

            No run was created, because the session was at its limit of open workflow runs, which are runs that have not ended. Only `workflow_run.error` carries this type.

            - `type: "max_workflow_runs_error"`

            - `message: string`

              Short explanation written by the server. It never contains content from the run or its agents.

      - `BetaManagedAgentsWorkflowRunResultStopped object`

        The agent stopped the run.

        - `type: "stopped"`

    - `workflow_run_id: string`

      Identifier of the run. The same value is on all of the run's `workflow_run.*` events.

  - `BetaManagedAgentsWorkflowRunPhaseStartedEvent object`

    A workflow run's plan entered a phase.

    - `type: "workflow_run.phase_started"`

    - `id: string`

      Unique identifier for this event.

    - `processed_at: string`

      Timestamp when this event was processed.

      format: date-time

    - `workflow_run_id: string`

      Identifier of the run. The same value is on all of the run's `workflow_run.*` events.

    - `workflow_run_phase_id: string`

      Identifier of the phase, as in `phases` on the run's `workflow_run.created` event.

  - `BetaManagedAgentsWorkflowRunPhaseEndedEvent object`

    A workflow run's plan left a phase, or the run's end closed it. Emitted once for every `workflow_run.phase_started` event, before the run's `workflow_run.status_ended` event. The event does not say whether the plan finished the phase's work, or why it left.

    - `type: "workflow_run.phase_ended"`

    - `id: string`

      Unique identifier for this event.

    - `phase_started_id: string`

      Identifier of the `workflow_run.phase_started` event that opened the phase.

    - `processed_at: string`

      Timestamp when this event was processed.

      format: date-time

    - `workflow_run_id: string`

      Identifier of the run. The same value is on all of the run's `workflow_run.*` events.

    - `workflow_run_phase_id: string`

      Identifier of the phase, as in `phases` on the run's `workflow_run.created` event.

  - `BetaManagedAgentsWorkflowRunStatusRunningEvent object`

    A workflow run is running. Emitted when the run starts to execute, and each time it resumes after being idle. A run that starts idle emits `workflow_run.status_idle` first.

    - `type: "workflow_run.status_running"`

    - `id: string`

      Unique identifier for this event.

    - `processed_at: string`

      Timestamp when this event was processed.

      format: date-time

    - `workflow_run_id: string`

      Identifier of the run. The same value is on all of the run's `workflow_run.*` events.

  - `BetaManagedAgentsWorkflowRunStatusIdleEvent object`

    A workflow run is idle. Emitted each time the run goes idle, whatever the cause. If the run ends while idle, no `workflow_run.status_running` comes between this event and its `workflow_run.status_ended`.

    - `type: "workflow_run.status_idle"`

    - `id: string`

      Unique identifier for this event.

    - `processed_at: string`

      Timestamp when this event was processed.

      format: date-time

    - `workflow_run_id: string`

      Identifier of the run. The same value is on all of the run's `workflow_run.*` events.

  - `BetaManagedAgentsWorkflowRunErrorEvent object`

    A workflow run met an error, or an error kept a run from being created. A run that ends with a `result.type` of `error` emits this event before its `workflow_run.status_ended`, with the same `error`.

    - `type: "workflow_run.error"`

    - `id: string`

      Unique identifier for this event.

    - `error: BetaManagedAgentsWorkflowRunErrorObject`

      Why the run did not finish, or was not created.

    - `processed_at: string`

      Timestamp when this event was processed.

      format: date-time

    - `workflow_run_id: string or null`

      Identifier of the run that met the error, or `null` when the error kept a run from being created.

- `next_page: optional string or null`

  Opaque cursor for the next page. Null when no more results.

## Example

```bash
curl https://api.anthropic.com/v1/sessions/$SESSION_ID/events \
    -H 'anthropic-version: 2026-10-21' \
    -H 'anthropic-beta: managed-agents-2026-04-01' \
    -H "Authorization: Bearer $ANTHROPIC_API_KEY"
```

### Response (200)

```json
{
  "data": [
    {
      "id": "sevt_011CZkZGPp1iBcp4kaQSihUm",
      "content": [
        {
          "text": "Where is my order #1234?",
          "type": "text"
        }
      ],
      "type": "user.message",
      "processed_at": "2026-03-15T10:00:00Z"
    },
    {
      "id": "sevt_011CZkZHPq1jCdq5mbRTjiVn",
      "content": [
        {
          "text": "Let me look up order #1234 for you.",
          "type": "text"
        }
      ],
      "processed_at": "2026-03-15T10:00:00Z",
      "type": "agent.message"
    }
  ],
  "next_page": "page_MjAyNS0wNS0xNFQwMDowMDowMFo="
}
```

## Example (Claude Platform on AWS)

```bash
curl https://aws-external-anthropic.$AWS_REGION.api.aws/v1/sessions/$SESSION_ID/events \
    -H 'anthropic-version: 2026-10-21' \
    -H 'anthropic-beta: managed-agents-2026-04-01' \
    --aws-sigv4 "aws:amz:$AWS_REGION:aws-external-anthropic" \
    --user "$AWS_ACCESS_KEY_ID:$AWS_SECRET_ACCESS_KEY" \
    -H "x-amz-security-token: $AWS_SESSION_TOKEN" \
    -H "anthropic-workspace-id: $ANTHROPIC_AWS_WORKSPACE_ID"
```

## Example (Google Cloud, Anthropic managed)

```bash
curl https://claude.googleapis.com/v1/projects/$ANTHROPIC_GOOGLE_CLOUD_PROJECT/locations/global/workspaces/$ANTHROPIC_GOOGLE_CLOUD_WORKSPACE_ID/invoke/v1/sessions/$SESSION_ID/events \
    -H 'anthropic-version: 2026-10-21' \
    -H 'anthropic-beta: managed-agents-2026-04-01' \
    -H "Authorization: Bearer $(gcloud auth application-default print-access-token)"
```