---
title: List External Keys
url: https://platform.claude.com/docs/en/api/beta/organization/external_keys/list
---

# List External Keys

**GET** `/v1/organizations/external_keys`

List external key configs in the caller's organization.

Results are ordered by creation time (newest first). Use the
`next_page` cursor from the response to fetch subsequent pages.

## Query parameters

- `limit: optional number`

  Number of results per page.

  default: 20, minimum: 1, maximum: 100

- `page: optional string`

  Opaque cursor from a previous response's `next_page`.

## Headers

- `"anthropic-version": optional string`

  The version of the Claude API you want to use.

  Read more about versioning and our version history [here](https://platform.claude.com/docs/en/api/versioning?sdk=http).

## Returns

- `data: array of BetaExternalKey`

  - `type: "external_key"`

    default: external_key

  - `id: string`

    Identifier of the external key config: a tagged ID prefixed `ekey_`, or, on Claude Platform on AWS, an AWS KMS key's ARN.

  - `attachment: BetaExternalKeyAttachedAttachment or BetaExternalKeyUnattachedAttachment`

    Whether any workspace uses this config to encrypt its data — counting live and archived workspaces (an archived workspace's data remains encrypted under the config), excluding deleted ones. Only an attached config is used by the encryption path; an `unattached` config is inert and can be deleted.

    - `BetaExternalKeyAttachedAttachment object`

      - `type: "attached"`

        default: attached

    - `BetaExternalKeyUnattachedAttachment object`

      - `type: "unattached"`

        default: unattached

  - `created_at: string`

    format: date-time

  - `display_name: string or null`

    Human-friendly display name. Null if none was set.

  - `geo: string`

    Data residency geo. Selects the region this key is used in.

  - `provider_config: BetaAWSExternalKeyConfig or BetaGCPExternalKeyConfig or BetaAzureExternalKeyConfig`

    KMS provider identity and auth coordinates.

    - `BetaAWSExternalKeyConfig object`

      - `type: "aws"`

      - `kms_arn: string`

        Full ARN of the AWS KMS key. On Claude Platform on AWS, alias ARNs are rejected, and your organization's own key must be a single-Region key.

        maxLength: 2048

      - `region: optional string or null`

        AWS region. Derived from `kms_arn` if omitted.

      - `role_arn: optional string or null`

        **Deprecated**: Leave this field out.

        IAM role ARN. This field is ignored.

    - `BetaGCPExternalKeyConfig object`

      - `type: "gcp"`

      - `key_name: string`

        Full resource name of the Cloud KMS key.

    - `BetaAzureExternalKeyConfig object`

      - `type: "azure"`

      - `key_name: string`

        Name of the key within the vault.

      - `tenant_id: string`

        Azure AD tenant ID.

      - `vault_uri: string`

        Key Vault data-plane URI — `https://{vault-name}.vault.azure.net` or `https://{hsm-name}.managedhsm.azure.net`.

      - `client_id: optional string or null`

        Azure AD application (client) ID. Omit to use Anthropic's multitenant app. Provide only if using a single-tenant app registration in the customer's directory.

  - `updated_at: string`

    format: date-time

  - `user_profile_id: string or null`

    ID of the user profile the key is bound to, or null if the key is not bound to one. A key bound to a user profile can only be attached to a Workspace that has the same user profile. A key that isn't bound can only be attached to a Workspace that has no user profile.

- `next_page: string or null`

  Opaque cursor for the next page, or null if no more results. Pass as `?page=` to fetch the next page.

## Example

```bash
curl https://api.anthropic.com/v1/organizations/external_keys \
    -H 'anthropic-version: 2026-10-21' \
    -H "Authorization: Bearer $ANTHROPIC_API_KEY"
```

### Response (200)

```json
{
  "data": [
    {
      "id": "ekey_01SDCCSbTxrXDpWc1phhtcfK",
      "attachment": {
        "type": "attached"
      },
      "created_at": "2024-10-30T23:58:27.427722Z",
      "display_name": "prod-us-key",
      "geo": "us",
      "provider_config": {
        "kms_arn": "arn:aws:kms:us-east-1:111122223333:key/abcd1234-5678-90ab-cdef-000011112222",
        "type": "aws",
        "region": "us-east-1",
        "role_arn": "arn:aws:iam::111122223333:role/anthropic-cmek"
      },
      "type": "external_key",
      "updated_at": "2024-10-30T23:58:27.427722Z",
      "user_profile_id": "uprof_01SDCCSbTxrXDpWc1phhtcfK"
    }
  ],
  "next_page": "next_page"
}
```

## Example (Claude Platform on AWS)

```bash
curl https://aws-external-anthropic.$AWS_REGION.api.aws/v1/organizations/external_keys \
    -H 'anthropic-version: 2026-10-21' \
    --aws-sigv4 "aws:amz:$AWS_REGION:aws-external-anthropic" \
    --user "$AWS_ACCESS_KEY_ID:$AWS_SECRET_ACCESS_KEY" \
    -H "x-amz-security-token: $AWS_SESSION_TOKEN" \
    -H "anthropic-workspace-id: $ANTHROPIC_AWS_WORKSPACE_ID"
```

## Example (Google Cloud, Anthropic managed)

```bash
curl https://claude.googleapis.com/v1/projects/$ANTHROPIC_GOOGLE_CLOUD_PROJECT/locations/global/claudeOrganization/invoke/v1/organizations/external_keys \
    -H 'anthropic-version: 2026-10-21' \
    -H "Authorization: Bearer $(gcloud auth application-default print-access-token)"
```