---
title: List External Storage
url: https://platform.claude.com/docs/en/api/beta/organization/external_storage/list
---

# List External Storage

**GET** `/v1/organizations/external_storage`

List the organization's External Storage, newest first.

## Query parameters

- `limit: optional number`

  Number of results per page.

  default: 20, minimum: 1, maximum: 1000

- `page: optional string`

  Opaque cursor from a previous response's `next_page`.

- `"user_profile_ids[]": optional array of string`

  Returns only External Storage bound to one of these user profile IDs (`uprof_...`). An empty entry matches storage bound to no user profile. At most 10 entries, counting repeats.

  maxItems: 10

## Headers

- `"anthropic-version": optional string`

  The version of the Claude API you want to use.

  Read more about versioning and our version history [here](https://platform.claude.com/docs/en/api/versioning?sdk=http).

- `"anthropic-beta": array of AnthropicBeta`

  This endpoint is in beta: requests must send `efs-2026-10-01` in this header.

  - `string`

  - `"computer-use-2024-10-22"`

  - `"computer-use-2025-01-24"`

  - `"output-128k-2025-02-19"`

  - `"mcp-client-2025-04-04"`

  - `"mcp-client-2025-11-20"`

  - `"dev-full-thinking-2025-05-14"`

  - `"interleaved-thinking-2025-05-14"`

  - `"code-execution-2025-05-22"`

  - `"context-1m-2025-08-07"`

  - `"context-management-2025-06-27"`

  - `"model-context-window-exceeded-2025-08-26"`

  - `"fast-mode-2026-02-01"`

  - `"output-300k-2026-03-24"`

  - `"user-profiles-2026-03-24"`

  - `"user-profiles-2026-08-18"`

  - `"user-profiles-2026-09-04"`

  - `"advisor-tool-2026-03-01"`

  - `"managed-agents-2026-04-01"`

  - `"dreaming-2026-04-21"`

  - `"thinking-token-count-2026-05-13"`

  - `"server-side-fallback-2026-06-01"`

  - `"server-side-fallback-2026-07-01"`

  - `"fallback-credit-2026-06-01"`

  - `"fallback-credit-2026-07-01"`

  - `"agent-memory-2026-07-22"`

  - `"mid-conversation-tool-changes-2026-07-01"`

  - `"compact-2026-01-12"`

  - `"computer-use-2025-11-24"`

  - `"mcp-tunnels-2026-06-22"`

  - `"structured-outputs-2025-11-13"`

  - `"task-budgets-2026-03-13"`

  - `"thinking-display-updates-2026-08-18"`

  - `"mid-conversation-output-config-2026-07-01"`

  - `"thinking-binding-controls-2026-08-01"`

  - `"mid-conversation-system-clear-at-2026-08-21"`

  - `"compact-2026-09-04"`

  - `"inline-tools-2026-09-15"`

  - `"mcp-client-2026-09-15"`

  - `"ce-plugins-2026-09-01"`

  - `"spend-limit-reads-2026-09-26"`

  - `"telemetry-destinations-2026-08-11"`

  - `"webhooks-2026-10-07"`

  - `"admin-user-sign-out-2026-10-08"`

  - `"message-threads-2026-08-12"`

  - `"analytics-usage-cost-2026-08-24"`

  - `"experimental-claude-tag-2026-10-21"`

  - `"admin-ip-allowlist-2026-10-22"`

  - `"ce-claude-code-managed-settings-2026-10-06"`

  - `"ce-connectors-2026-09-16"`

  - `"ce-project-tags-2026-10-09"`

  - `"efs-2026-10-01"`

  - `"google-managed-data-controls-2026-09-01"`

  - `"mcp-client-2026-11-21"`

  - `"platform-efs-attestation-2026-11-05"`

  - `"resumption-2026-10-08"`

  - `"thinking-display-titles-2026-12-01"`

  - `"user-profiles-billing-2026-10-01"`

## Returns

- `data: array of BetaExternalStorage`

  - `type: "external_storage"`

    default: external_storage

  - `id: string`

    The External Storage ID, which starts with `estrg_`. Through Claude Platform on AWS, storage whose `provider_config.type` is `aws` has its bucket ARN as its ID instead: `arn:<partition>:s3:::<bucket_name>`, where `<partition>` is the partition of the bucket's region.

  - `created_at: string`

    format: date-time

  - `display_name: string or null`

    Human-friendly display name. Null if none was set.

  - `provider_config: BetaAWSExternalStorageConfig or BetaGCPExternalStorageConfig`

    - `BetaAWSExternalStorageConfig object`

      An Amazon S3 bucket.

      - `type: "aws"`

        default: aws

      - `account_id: string`

        12-digit ID of the AWS account that owns the bucket.

      - `bucket_name: string`

        The bucket's name, without `s3://`.

      - `region: string`

        The bucket's AWS region.

    - `BetaGCPExternalStorageConfig object`

      A Google Cloud Storage bucket.

      - `type: "gcp"`

        default: gcp

      - `bucket_name: string`

        The bucket's name, without `gs://`.

      - `project_number: string`

        Number of the Google Cloud project that holds the bucket.

      - `region: string`

        The bucket's Google Cloud region.

  - `setup_template_version: string or null`

    The version of Anthropic's setup template whose IAM role names this storage was found to use at activation. Null if no version was recorded, as for storage not yet activated or not on S3.

  - `status: BetaPendingConfigurationExternalStorageStatus or BetaAvailableExternalStorageStatus or BetaActiveExternalStorageStatus or BetaDrainingExternalStorageStatus`

    - `BetaPendingConfigurationExternalStorageStatus object`

      The storage isn't verified yet.

      - `type: "pending_configuration"`

        default: pending_configuration

    - `BetaAvailableExternalStorageStatus object`

      The storage is verified, no Workspace has it attached, and Anthropic doesn't use
      the bucket.

      - `type: "available"`

        default: available

      - `healthy: boolean`

        Whether the bucket passed its latest recorded check. It can stay `true` after the bucket stops working, so don't use it for monitoring.

      - `last_checked_at: string`

        When the bucket's latest recorded check ran, in RFC 3339.

        format: date-time

    - `BetaActiveExternalStorageStatus object`

      At least one Workspace has the storage attached.

      - `type: "active"`

        default: active

      - `healthy: boolean`

        Whether the bucket passed its latest recorded check. It can stay `true` after the bucket stops working, so don't use it for monitoring.

      - `last_checked_at: string`

        When the bucket's latest recorded check ran, in RFC 3339.

        format: date-time

    - `BetaDrainingExternalStorageStatus object`

      No Workspace has the storage attached. A Workspace can attach it again, unless
      `removal_started` is true.

      - `type: "draining"`

        default: draining

      - `healthy: boolean`

        Whether the bucket passed its latest recorded check. It can stay `true` after the bucket stops working, so don't use it for monitoring.

      - `last_checked_at: string`

        When the bucket's latest recorded check ran, in RFC 3339.

        format: date-time

      - `removal_started: boolean`

        True once a delete has started removing this storage, which can't be undone. It then can't be attached, and another delete finishes the removal.

        default: false

  - `updated_at: string`

    format: date-time

  - `user_profile_id: string or null`

    The user profile the storage is bound to, or null.

- `next_page: string or null`

  Opaque cursor for the next page, or null if no more results. Pass as `?page=` to fetch the next page.

## Example

```bash
curl https://api.anthropic.com/v1/organizations/external_storage \
    -H 'anthropic-version: 2026-10-21' \
    -H 'anthropic-beta: efs-2026-10-01' \
    -H "Authorization: Bearer $ANTHROPIC_API_KEY"
```

### Response (200)

```json
{
  "data": [
    {
      "id": "estrg_01SDCCSbTxrXDpWc1phhtcfK",
      "created_at": "2024-10-30T23:58:27.427722Z",
      "display_name": "display_name",
      "provider_config": {
        "account_id": "111122223333",
        "bucket_name": "acme-safety-retention",
        "region": "us-east-1",
        "type": "aws"
      },
      "setup_template_version": "2",
      "status": {
        "type": "pending_configuration"
      },
      "type": "external_storage",
      "updated_at": "2024-10-30T23:58:27.427722Z",
      "user_profile_id": "uprof_01SDCCSbTxrXDpWc1phhtcfK"
    }
  ],
  "next_page": "next_page"
}
```

## Example (Claude Platform on AWS)

```bash
curl https://aws-external-anthropic.$AWS_REGION.api.aws/v1/organizations/external_storage \
    -H 'anthropic-version: 2026-10-21' \
    -H 'anthropic-beta: efs-2026-10-01' \
    --aws-sigv4 "aws:amz:$AWS_REGION:aws-external-anthropic" \
    --user "$AWS_ACCESS_KEY_ID:$AWS_SECRET_ACCESS_KEY" \
    -H "x-amz-security-token: $AWS_SESSION_TOKEN" \
    -H "anthropic-workspace-id: $ANTHROPIC_AWS_WORKSPACE_ID"
```