---
title: List Federation Issuers
url: https://platform.claude.com/docs/en/api/beta/organization/federation/issuers/list
---

# List Federation Issuers

**GET** `/v1/organizations/federation_issuers`

**Requires an OAuth access token with the `org:admin` scope**, from `ant auth login --scope org:admin` or a workload identity federation rule; Admin API keys are not accepted. See [Manage WIF with the Admin API](https://platform.claude.com/docs/en/manage-claude/wif-admin-api?sdk=http).

List federation issuers in your organization.

Archived issuers are excluded unless `include_archived=true`.

## Query parameters

- `include_archived: optional boolean`

  Include archived resources. Defaults to false.

  default: false

- `limit: optional number`

  Number of results per page.

  default: 20, minimum: 1, maximum: 100

- `page: optional string`

  Opaque cursor from a previous response's `next_page`.

## Headers

- `"anthropic-version": optional string`

  The version of the Claude API you want to use.

  Read more about versioning and our version history [here](https://platform.claude.com/docs/en/api/versioning?sdk=http).

- `"anthropic-beta": optional array of AnthropicBeta`

  Optional header to specify the beta version(s) you want to use.

  - `string`

  - `"computer-use-2024-10-22"`

  - `"computer-use-2025-01-24"`

  - `"output-128k-2025-02-19"`

  - `"mcp-client-2025-04-04"`

  - `"mcp-client-2025-11-20"`

  - `"dev-full-thinking-2025-05-14"`

  - `"interleaved-thinking-2025-05-14"`

  - `"code-execution-2025-05-22"`

  - `"context-1m-2025-08-07"`

  - `"context-management-2025-06-27"`

  - `"model-context-window-exceeded-2025-08-26"`

  - `"fast-mode-2026-02-01"`

  - `"output-300k-2026-03-24"`

  - `"user-profiles-2026-03-24"`

  - `"user-profiles-2026-08-18"`

  - `"user-profiles-2026-09-04"`

  - `"advisor-tool-2026-03-01"`

  - `"managed-agents-2026-04-01"`

  - `"dreaming-2026-04-21"`

  - `"thinking-token-count-2026-05-13"`

  - `"server-side-fallback-2026-06-01"`

  - `"server-side-fallback-2026-07-01"`

  - `"fallback-credit-2026-06-01"`

  - `"fallback-credit-2026-07-01"`

  - `"agent-memory-2026-07-22"`

  - `"mid-conversation-tool-changes-2026-07-01"`

  - `"compact-2026-01-12"`

  - `"computer-use-2025-11-24"`

  - `"mcp-tunnels-2026-06-22"`

  - `"structured-outputs-2025-11-13"`

  - `"task-budgets-2026-03-13"`

  - `"thinking-display-updates-2026-08-18"`

  - `"mid-conversation-output-config-2026-07-01"`

  - `"thinking-binding-controls-2026-08-01"`

  - `"mid-conversation-system-clear-at-2026-08-21"`

  - `"compact-2026-09-04"`

  - `"inline-tools-2026-09-15"`

  - `"mcp-client-2026-09-15"`

  - `"ce-plugins-2026-09-01"`

  - `"spend-limit-reads-2026-09-26"`

  - `"telemetry-destinations-2026-08-11"`

  - `"webhooks-2026-10-07"`

  - `"admin-user-sign-out-2026-10-08"`

  - `"message-threads-2026-08-12"`

  - `"analytics-usage-cost-2026-08-24"`

  - `"experimental-claude-tag-2026-10-21"`

  - `"admin-ip-allowlist-2026-10-22"`

  - `"ce-claude-code-managed-settings-2026-10-06"`

  - `"ce-connectors-2026-09-16"`

  - `"ce-project-tags-2026-10-09"`

  - `"efs-2026-10-01"`

  - `"google-managed-data-controls-2026-09-01"`

  - `"mcp-client-2026-11-21"`

  - `"platform-efs-attestation-2026-11-05"`

  - `"resumption-2026-10-08"`

  - `"thinking-display-titles-2026-12-01"`

  - `"user-profiles-billing-2026-10-01"`

## Returns

- `data: array of BetaFederationIssuer`

  - `type: "federation_issuer"`

    default: federation_issuer

  - `id: string`

    Tagged ID of the federation issuer.

  - `archived_at: string or null`

    If set, all rules referencing this issuer reject token exchange.

    format: date-time

  - `archived_by_actor_id: string or null`

    Tagged ID (`user_`/`svac_`) of the actor that archived this issuer.

  - `check_jti: boolean`

    Whether the jwt-bearer exchange enforces JTI single-use (replay protection) for tokens from this issuer. Applies only to assertions carrying a `jti` claim; tokens without one are accepted without single-use enforcement.

  - `created_at: string`

    When this issuer was created.

    format: date-time

  - `created_by_actor_id: string or null`

    Tagged ID (`user_`/`svac_`) of the actor that created this issuer.

  - `issuer_url: string`

    The `iss` claim value. Incoming JWTs must match exactly.

  - `jwks: BetaJWKSDiscovery or BetaJWKSExplicitURL or BetaJWKSInline`

    How signing keys are obtained for signature verification.

    - `BetaJWKSDiscovery object`

      JWKS via the issuer's OIDC discovery document.

      - `type: "discovery"`

      - `ca_cert_pem: optional string or null`

        Optional custom CA (PEM) for TLS verification of the JWKS fetch.

        maxLength: 8192

      - `discovery_base: optional string or null`

        Set when the discovery URL differs from `issuer_url`.

    - `BetaJWKSExplicitURL object`

      JWKS fetched from a fixed endpoint.

      - `type: "explicit_url"`

      - `url: string`

        JWKS endpoint.

        minLength: 1

      - `ca_cert_pem: optional string or null`

        Optional custom CA (PEM) for TLS verification of the JWKS fetch.

        maxLength: 8192

    - `BetaJWKSInline object`

      JWKS supplied directly; no network fetch.

      - `type: "inline"`

      - `keys: array of map[unknown]`

        Inline JWK objects.

        minItems: 1

  - `jwks_polling_disabled_at: string or null`

    If set, Anthropic's JWKS poller has paused polling for this issuer after repeated fetch failures. Re-enable by sending `jwks_polling_disabled: false` via the issuer update endpoint (POST) once the upstream JWKS endpoint is fixed. You may need a Console session for this if the issuer backs a rule with any scope other than `workspace:developer` or `workspace:inference`. See [Permissions and constraints](https://platform.claude.com/docs/en/manage-claude/wif-admin-api?sdk=http#permissions-and-constraints).

    format: date-time

  - `max_jwt_lifetime_seconds: number`

    Maximum allowed iat→exp spread for assertions from this issuer (1-176400 seconds, i.e. up to 49h). Assertions must carry both `iat` and `exp`; a missing `iat` is rejected.

  - `name: string`

    Admin-chosen slug identifier.

  - `poll_status: BetaFederationIssuerPollStatus or null`

    Live state of Anthropic's JWKS polling for this issuer. Populated on both single-issuer retrieval and list responses, including archived issuers. Typically null for inline-key issuers (no polling), or when poll status is temporarily unavailable or polling has not started yet.

    - `consecutive_failures: number`

      Consecutive fetch failures since the last success.

    - `last_fetched_at: string or null`

      When the last successful fetch completed.

      format: date-time

    - `next_poll_at: string or null`

      When the next fetch is scheduled. Null if paused.

      format: date-time

  - `updated_at: string`

    When this issuer was last updated.

    format: date-time

  - `updated_by_actor_id: string or null`

    Tagged ID (`user_`/`svac_`) of the actor that last updated this issuer.

- `next_page: string or null`

  Opaque cursor for the next page, or null if no more results.

## Example

```bash
curl https://api.anthropic.com/v1/organizations/federation_issuers \
    -H 'anthropic-version: 2026-10-21' \
    -H "Authorization: Bearer $ANTHROPIC_API_KEY"
```

### Response (200)

```json
{
  "data": [
    {
      "id": "fdis_01SDCCSbTxrXDpWc1phhtcfK",
      "archived_at": "2019-12-27T18:11:19.117Z",
      "archived_by_actor_id": "archived_by_actor_id",
      "check_jti": true,
      "created_at": "2024-10-30T23:58:27.427722Z",
      "created_by_actor_id": "created_by_actor_id",
      "issuer_url": "https://token.actions.githubusercontent.com",
      "jwks": {
        "type": "discovery",
        "ca_cert_pem": "ca_cert_pem",
        "discovery_base": "discovery_base"
      },
      "jwks_polling_disabled_at": "2019-12-27T18:11:19.117Z",
      "max_jwt_lifetime_seconds": 0,
      "name": "github-actions",
      "poll_status": {
        "consecutive_failures": 0,
        "last_fetched_at": "2019-12-27T18:11:19.117Z",
        "next_poll_at": "2019-12-27T18:11:19.117Z"
      },
      "type": "federation_issuer",
      "updated_at": "2024-10-30T23:58:27.427722Z",
      "updated_by_actor_id": "updated_by_actor_id"
    }
  ],
  "next_page": "next_page"
}
```