---
title: List Federation Rule Workspaces
url: https://platform.claude.com/docs/en/api/beta/organization/federation/rules/workspaces/list
---

# List Federation Rule Workspaces

**GET** `/v1/organizations/federation_rules/{federation_rule_id}/workspaces`

**Requires an OAuth access token with the `org:admin` scope**, from `ant auth login --scope org:admin` or a workload identity federation rule; Admin API keys are not accepted. See [Manage WIF with the Admin API](https://platform.claude.com/docs/en/manage-claude/wif-admin-api?sdk=http).

List workspaces where this federation rule is enabled.

Returns all workspace enablements in a single response; the `limit` and
`page` parameters are accepted but have no effect, and `next_page` is
always `null`. Returns explicit per-workspace enablements only; for
rules with `applies_to_all_workspaces` or a legacy single
`workspace_id`, check those fields on the rule itself.

## Path parameters

- `federation_rule_id: string`

  ID of the federation rule.

## Query parameters

- `limit: optional number`

  Number of results per page.

  default: 20, minimum: 1, maximum: 100

- `page: optional string`

  Opaque cursor from a previous response's `next_page`.

## Headers

- `"anthropic-version": optional string`

  The version of the Claude API you want to use.

  Read more about versioning and our version history [here](https://platform.claude.com/docs/en/api/versioning?sdk=http).

- `"anthropic-beta": optional array of AnthropicBeta`

  Optional header to specify the beta version(s) you want to use.

  - `string`

  - `"computer-use-2024-10-22"`

  - `"computer-use-2025-01-24"`

  - `"output-128k-2025-02-19"`

  - `"mcp-client-2025-04-04"`

  - `"mcp-client-2025-11-20"`

  - `"dev-full-thinking-2025-05-14"`

  - `"interleaved-thinking-2025-05-14"`

  - `"code-execution-2025-05-22"`

  - `"context-1m-2025-08-07"`

  - `"context-management-2025-06-27"`

  - `"model-context-window-exceeded-2025-08-26"`

  - `"fast-mode-2026-02-01"`

  - `"output-300k-2026-03-24"`

  - `"user-profiles-2026-03-24"`

  - `"user-profiles-2026-08-18"`

  - `"user-profiles-2026-09-04"`

  - `"advisor-tool-2026-03-01"`

  - `"managed-agents-2026-04-01"`

  - `"dreaming-2026-04-21"`

  - `"thinking-token-count-2026-05-13"`

  - `"server-side-fallback-2026-06-01"`

  - `"server-side-fallback-2026-07-01"`

  - `"fallback-credit-2026-06-01"`

  - `"fallback-credit-2026-07-01"`

  - `"agent-memory-2026-07-22"`

  - `"mid-conversation-tool-changes-2026-07-01"`

  - `"compact-2026-01-12"`

  - `"computer-use-2025-11-24"`

  - `"mcp-tunnels-2026-06-22"`

  - `"structured-outputs-2025-11-13"`

  - `"task-budgets-2026-03-13"`

  - `"thinking-display-updates-2026-08-18"`

  - `"mid-conversation-output-config-2026-07-01"`

  - `"thinking-binding-controls-2026-08-01"`

  - `"mid-conversation-system-clear-at-2026-08-21"`

  - `"compact-2026-09-04"`

  - `"inline-tools-2026-09-15"`

  - `"mcp-client-2026-09-15"`

  - `"ce-plugins-2026-09-01"`

  - `"spend-limit-reads-2026-09-26"`

  - `"telemetry-destinations-2026-08-11"`

  - `"webhooks-2026-10-07"`

  - `"admin-user-sign-out-2026-10-08"`

  - `"message-threads-2026-08-12"`

  - `"analytics-usage-cost-2026-08-24"`

  - `"experimental-claude-tag-2026-10-21"`

  - `"admin-ip-allowlist-2026-10-22"`

  - `"ce-claude-code-managed-settings-2026-10-06"`

  - `"ce-connectors-2026-09-16"`

  - `"ce-project-tags-2026-10-09"`

  - `"efs-2026-10-01"`

  - `"google-managed-data-controls-2026-09-01"`

  - `"mcp-client-2026-11-21"`

  - `"platform-efs-attestation-2026-11-05"`

  - `"resumption-2026-10-08"`

  - `"thinking-display-titles-2026-12-01"`

  - `"user-profiles-billing-2026-10-01"`

## Returns

- `data: array of BetaFederationRuleWorkspace`

  - `type: "federation_rule_workspace"`

    default: federation_rule_workspace

  - `created_at: string`

    When this workspace was enabled for the rule.

    format: date-time

  - `created_by_actor_id: string or null`

    Tagged ID (`user_...` or `svac_...`) of the actor that enabled this workspace for the rule, if known.

  - `federation_rule_id: string`

    Tagged ID of the federation rule.

  - `workspace_id: string`

    Tagged ID of the workspace this rule is enabled for.

  - `workspace_name: string or null`

    Workspace display name. Populated when listing; null in the enable response.

- `next_page: string or null`

  Opaque cursor for the next page; null when there are no more results.

## Example

```bash
curl https://api.anthropic.com/v1/organizations/federation_rules/$FEDERATION_RULE_ID/workspaces \
    -H 'anthropic-version: 2026-10-21' \
    -H "Authorization: Bearer $ANTHROPIC_API_KEY"
```

### Response (200)

```json
{
  "data": [
    {
      "created_at": "2024-10-30T23:58:27.427722Z",
      "created_by_actor_id": "created_by_actor_id",
      "federation_rule_id": "federation_rule_id",
      "type": "federation_rule_workspace",
      "workspace_id": "workspace_id",
      "workspace_name": "workspace_name"
    }
  ],
  "next_page": "next_page"
}
```