---
title: List Federation Rules
url: https://platform.claude.com/docs/en/api/beta/organization/federation/rules/list
---

# List Federation Rules

**GET** `/v1/organizations/federation_rules`

**Requires an OAuth access token with the `org:admin` scope**, from `ant auth login --scope org:admin` or a workload identity federation rule; Admin API keys are not accepted. See [Manage WIF with the Admin API](https://platform.claude.com/docs/en/manage-claude/wif-admin-api?sdk=http).

List federation rules in your organization.

Optionally filter by issuer with `issuer_id`. Archived rules are excluded
unless `include_archived=true`.

## Query parameters

- `include_archived: optional boolean`

  Include archived resources. Defaults to false.

  default: false

- `issuer_id: optional string`

  Filter to rules referencing this federation issuer.

- `limit: optional number`

  Number of results per page.

  default: 20, minimum: 1, maximum: 100

- `page: optional string`

  Opaque cursor from a previous response's `next_page`.

## Headers

- `"anthropic-version": optional string`

  The version of the Claude API you want to use.

  Read more about versioning and our version history [here](https://platform.claude.com/docs/en/api/versioning?sdk=http).

- `"anthropic-beta": optional array of AnthropicBeta`

  Optional header to specify the beta version(s) you want to use.

  - `string`

  - `"computer-use-2024-10-22"`

  - `"computer-use-2025-01-24"`

  - `"output-128k-2025-02-19"`

  - `"mcp-client-2025-04-04"`

  - `"mcp-client-2025-11-20"`

  - `"dev-full-thinking-2025-05-14"`

  - `"interleaved-thinking-2025-05-14"`

  - `"code-execution-2025-05-22"`

  - `"context-1m-2025-08-07"`

  - `"context-management-2025-06-27"`

  - `"model-context-window-exceeded-2025-08-26"`

  - `"fast-mode-2026-02-01"`

  - `"output-300k-2026-03-24"`

  - `"user-profiles-2026-03-24"`

  - `"user-profiles-2026-08-18"`

  - `"user-profiles-2026-09-04"`

  - `"advisor-tool-2026-03-01"`

  - `"managed-agents-2026-04-01"`

  - `"dreaming-2026-04-21"`

  - `"thinking-token-count-2026-05-13"`

  - `"server-side-fallback-2026-06-01"`

  - `"server-side-fallback-2026-07-01"`

  - `"fallback-credit-2026-06-01"`

  - `"fallback-credit-2026-07-01"`

  - `"agent-memory-2026-07-22"`

  - `"mid-conversation-tool-changes-2026-07-01"`

  - `"compact-2026-01-12"`

  - `"computer-use-2025-11-24"`

  - `"mcp-tunnels-2026-06-22"`

  - `"structured-outputs-2025-11-13"`

  - `"task-budgets-2026-03-13"`

  - `"thinking-display-updates-2026-08-18"`

  - `"mid-conversation-output-config-2026-07-01"`

  - `"thinking-binding-controls-2026-08-01"`

  - `"mid-conversation-system-clear-at-2026-08-21"`

  - `"compact-2026-09-04"`

  - `"inline-tools-2026-09-15"`

  - `"mcp-client-2026-09-15"`

  - `"ce-plugins-2026-09-01"`

  - `"spend-limit-reads-2026-09-26"`

  - `"telemetry-destinations-2026-08-11"`

  - `"webhooks-2026-10-07"`

  - `"admin-user-sign-out-2026-10-08"`

  - `"message-threads-2026-08-12"`

  - `"analytics-usage-cost-2026-08-24"`

  - `"experimental-claude-tag-2026-10-21"`

  - `"admin-ip-allowlist-2026-10-22"`

  - `"ce-claude-code-managed-settings-2026-10-06"`

  - `"ce-connectors-2026-09-16"`

  - `"ce-project-tags-2026-10-09"`

  - `"efs-2026-10-01"`

  - `"google-managed-data-controls-2026-09-01"`

  - `"mcp-client-2026-11-21"`

  - `"platform-efs-attestation-2026-11-05"`

  - `"resumption-2026-10-08"`

  - `"thinking-display-titles-2026-12-01"`

  - `"user-profiles-billing-2026-10-01"`

## Returns

- `data: array of BetaFederationRule`

  - `type: "federation_rule"`

    default: federation_rule

  - `id: string`

    Tagged ID of the federation rule.

  - `applies_to_all_workspaces: boolean`

    When true, this rule is enabled for every workspace in the org (including ones created after the rule). `workspace_ids` is ignored at exchange time.

  - `archived_at: string or null`

    If set, this rule is archived and rejects token exchange.

    format: date-time

  - `archived_by_actor_id: string or null`

    Tagged ID (`user_`/`svac_`) of the actor that archived this rule.

  - `attributes: map[string] or null`

    CEL expressions extracting named values from claims. Not yet supported; always null.

  - `created_at: string`

    When this rule was created.

    format: date-time

  - `created_by_actor_id: string or null`

    Tagged ID (`user_`/`svac_`) of the actor that created this rule.

  - `description: string or null`

    Optional free-text description.

  - `issuer_id: string`

    Tagged ID of the issuer whose tokens this rule accepts.

  - `issuer_name: string or null`

    Issuer's display name at read time.

  - `match: BetaFederationRuleMatch`

    Conditions the verified JWT must satisfy for this rule to apply. All populated matcher fields must pass.

    - `audience: optional string or null`

      Exact match against the `aud` claim (any element if array). When omitted, the JWT's `aud` must still equal Anthropic's expected audience for the issuer; setting this field overrides that default.

      maxLength: 1024

    - `claims: optional map[string] or null`

      Exact-match `{claim: value}` pairs against top-level claims. Only string-valued claims can be matched; use `condition` for non-string claims.

    - `condition: optional string or null`

      CEL expression over claims for logic the structural fields can't express. Must evaluate to a boolean and may reference only the `claims` variable; a constant-true expression (such as `true`) is rejected with 400.

      maxLength: 4096

    - `subject_prefix: optional string or null`

      Match the verified JWT `sub` claim. Exact match unless the value ends with `*`, in which case it is a prefix match. Example: `repo:my-org/my-repo:ref:refs/heads/main`.

      maxLength: 1024

  - `name: string`

    Admin-chosen slug identifier.

  - `oauth_scope: string`

    Space-separated OAuth scopes granted on the minted token.

  - `target: BetaServiceAccountTarget`

    What this rule targets. Check `type` before reading the other fields. Tokens minted via a rule whose target `type` is `service_account` act as that service account.

    - `type: "service_account"`

    - `service_account_id: string`

      Tagged ID of the service account to mint tokens for.

    - `service_account_name: optional string or null`

      Service account's display name at read time. Ignored on writes.

  - `token_lifetime_seconds: number`

    Lifetime in seconds of access tokens minted via this rule. Minted tokens are capped at `max(60, min(this value, 2 × remaining assertion validity))` seconds.

  - `updated_at: string`

    When this rule was last updated.

    format: date-time

  - `updated_by_actor_id: string or null`

    Tagged ID (`user_`/`svac_`) of the actor that last updated this rule.

  - `workspace_id: string or null`

    Legacy single-workspace binding. Prefer `workspace_ids` and the `/federation_rules/{federation_rule_id}/workspaces` sub-resource for managing workspace enablement.

  - `workspace_ids: array of string`

    Tagged IDs of the workspaces this rule is enabled for. May be empty for older rules that only carry the legacy `workspace_id` binding. Ignored at exchange time when `applies_to_all_workspaces` is true (the list may still be non-empty).

- `next_page: string or null`

  Opaque cursor for the next page, or null if no more results.

## Example

```bash
curl https://api.anthropic.com/v1/organizations/federation_rules \
    -H 'anthropic-version: 2026-10-21' \
    -H "Authorization: Bearer $ANTHROPIC_API_KEY"
```

### Response (200)

```json
{
  "data": [
    {
      "id": "fdrl_01SDCCSbTxrXDpWc1phhtcfK",
      "applies_to_all_workspaces": true,
      "archived_at": "2019-12-27T18:11:19.117Z",
      "archived_by_actor_id": "archived_by_actor_id",
      "attributes": {
        "foo": "string"
      },
      "created_at": "2024-10-30T23:58:27.427722Z",
      "created_by_actor_id": "created_by_actor_id",
      "description": "description",
      "issuer_id": "issuer_id",
      "issuer_name": "issuer_name",
      "match": {
        "audience": "audience",
        "claims": {
          "foo": "string"
        },
        "condition": "condition",
        "subject_prefix": "subject_prefix"
      },
      "name": "prod-deploy-pipeline",
      "oauth_scope": "oauth_scope",
      "target": {
        "service_account_id": "svac_01SDCCSbTxrXDpWc1phhtcfK",
        "type": "service_account",
        "service_account_name": "service_account_name"
      },
      "token_lifetime_seconds": 0,
      "type": "federation_rule",
      "updated_at": "2024-10-30T23:58:27.427722Z",
      "updated_by_actor_id": "updated_by_actor_id",
      "workspace_id": "workspace_id",
      "workspace_ids": [
        "string"
      ]
    }
  ],
  "next_page": "next_page"
}
```