---
title: List Files
url: https://platform.claude.com/docs/en/api/beta/files/list
---

# List Files

**GET** `/v1/files`

List Files

## Query parameters

- `"ids[]": optional array of string`

  Restrict the result set to Files whose `id` is in this list. At most 100 entries (after de-duplication). Mutually exclusive with `page` and `limit`. When supplied, the response is always a single page (`next_page` is null). IDs that do not resolve to a visible File — including deleted Files — are silently omitted.

- `limit: optional number`

  Number of items to return per page.

  Defaults to `20`. Ranges from `1` to `1000`.

  default: 20, minimum: 1, maximum: 1000

- `page: optional string`

  Opaque page cursor returned in a prior list response's `next_page`. Prefixed `page_`.

- `scope_id: optional string`

  Filter by scope ID. Only returns files associated with the specified scope (e.g., a session ID).

## Headers

- `"anthropic-version": optional string`

  The version of the Claude API you want to use.

  Read more about versioning and our version history [here](https://platform.claude.com/docs/en/api/versioning?sdk=http).

- `"anthropic-beta": optional array of AnthropicBeta`

  Optional header to specify the beta version(s) you want to use.

  - `string`

  - `"computer-use-2024-10-22"`

  - `"computer-use-2025-01-24"`

  - `"output-128k-2025-02-19"`

  - `"mcp-client-2025-04-04"`

  - `"mcp-client-2025-11-20"`

  - `"dev-full-thinking-2025-05-14"`

  - `"interleaved-thinking-2025-05-14"`

  - `"code-execution-2025-05-22"`

  - `"context-1m-2025-08-07"`

  - `"context-management-2025-06-27"`

  - `"model-context-window-exceeded-2025-08-26"`

  - `"fast-mode-2026-02-01"`

  - `"output-300k-2026-03-24"`

  - `"user-profiles-2026-03-24"`

  - `"user-profiles-2026-08-18"`

  - `"user-profiles-2026-09-04"`

  - `"advisor-tool-2026-03-01"`

  - `"managed-agents-2026-04-01"`

  - `"dreaming-2026-04-21"`

  - `"thinking-token-count-2026-05-13"`

  - `"server-side-fallback-2026-06-01"`

  - `"server-side-fallback-2026-07-01"`

  - `"fallback-credit-2026-06-01"`

  - `"fallback-credit-2026-07-01"`

  - `"agent-memory-2026-07-22"`

  - `"mid-conversation-tool-changes-2026-07-01"`

  - `"compact-2026-01-12"`

  - `"computer-use-2025-11-24"`

  - `"mcp-tunnels-2026-06-22"`

  - `"structured-outputs-2025-11-13"`

  - `"task-budgets-2026-03-13"`

  - `"thinking-display-updates-2026-08-18"`

  - `"mid-conversation-output-config-2026-07-01"`

  - `"thinking-binding-controls-2026-08-01"`

  - `"mid-conversation-system-clear-at-2026-08-21"`

  - `"compact-2026-09-04"`

  - `"inline-tools-2026-09-15"`

  - `"mcp-client-2026-09-15"`

  - `"ce-plugins-2026-09-01"`

  - `"spend-limit-reads-2026-09-26"`

  - `"telemetry-destinations-2026-08-11"`

  - `"webhooks-2026-10-07"`

  - `"admin-user-sign-out-2026-10-08"`

  - `"message-threads-2026-08-12"`

  - `"analytics-usage-cost-2026-08-24"`

  - `"experimental-claude-tag-2026-10-21"`

  - `"admin-ip-allowlist-2026-10-22"`

  - `"ce-claude-code-managed-settings-2026-10-06"`

  - `"ce-connectors-2026-09-16"`

  - `"ce-project-tags-2026-10-09"`

  - `"efs-2026-10-01"`

  - `"google-managed-data-controls-2026-09-01"`

  - `"mcp-client-2026-11-21"`

  - `"platform-efs-attestation-2026-11-05"`

  - `"resumption-2026-10-08"`

  - `"thinking-display-titles-2026-12-01"`

  - `"user-profiles-billing-2026-10-01"`

- `"anthropic-workspace-id": optional string`

  Optional header to select the Workspace for this request. The value is a Workspace ID (for example, `wrkspc_011CZkZaBF1tNoB5wlCeusgy`).

  Only needed for credentials that can act on more than one Workspace. A credential that belongs to a specific Workspace may omit it; if sent, it must match that Workspace.

## Returns

- `data: array of BetaFileMetadata`

  List of file metadata objects.

  - `type: "file"`

    Object type.

    For files, this is always `"file"`.

  - `id: string`

    Unique object identifier.

    The format and length of IDs may change over time.

  - `created_at: string`

    RFC 3339 datetime string representing when the file was created.

    format: date-time

  - `filename: string`

    Original filename of the uploaded file.

    minLength: 1, maxLength: 500

  - `mime_type: string`

    MIME type of the file.

    minLength: 1, maxLength: 255

  - `size_bytes: number`

    Size of the file in bytes.

    minimum: 0

  - `downloadable: optional boolean`

    Whether the file can be downloaded.

    default: false

  - `expires_at: optional string or null`

    RFC 3339 datetime string representing when the file will expire and become unavailable for download. Null if the file does not expire. For files uploaded with `expires_in_seconds`, this is the upload time plus that value.

    format: date-time

  - `scope: optional BetaFileScope or null`

    The scope of this file, indicating the context in which it was created (e.g., a session).

    - `type: "session"`

      The type of scope (e.g., `"session"`).

    - `id: string`

      The ID of the scoping resource (e.g., the session ID).

- `next_page: optional string or null`

  Opaque cursor for the next page. Supply as `?page=` to fetch the next page; null when there are no more results.

## Errors

Any method can also return the general [HTTP errors](https://platform.claude.com/docs/en/api/errors?sdk=http).

Each code below is the value of `error.details.error_code` in the response body.

- `claude_code_key_creator_not_member` (HTTP status 400)

  The API key belongs to the Claude Code workspace, and the user who created it is no longer a member of the organization or of that workspace.

- `cmek_key_disabled` (HTTP status 400)

  The workspace's customer-managed encryption key is disabled or revoked. Re-enable the key, then retry.

- `cmek_key_network_blocked` (HTTP status 400)

  The key management service's network access controls blocked the request to the workspace's customer-managed encryption key. The key itself may be healthy.

- `organization_on_hold` (HTTP status 400)

  Anthropic has disabled the organization for trust and safety reasons. An organization disabled for any other reason, such as billing, does not get this code. `appeal_url`, when present, is where the organization can appeal.

## Example

```bash
curl https://api.anthropic.com/v1/files \
    -H 'anthropic-version: 2026-10-21' \
    -H "Authorization: Bearer $ANTHROPIC_API_KEY"
```

### Response (200)

```json
{
  "data": [
    {
      "id": "file_011CNha8iCJcU1wXNR6q4V8w",
      "created_at": "2025-04-15T18:37:24.100435Z",
      "filename": "document.pdf",
      "mime_type": "application/pdf",
      "size_bytes": 102400,
      "type": "file",
      "downloadable": false,
      "expires_at": "2025-05-15T18:37:24.100435Z",
      "scope": {
        "id": "id",
        "type": "session"
      }
    }
  ],
  "next_page": "next_page"
}
```

## Example (Claude Platform on AWS)

```bash
curl https://aws-external-anthropic.$AWS_REGION.api.aws/v1/files \
    -H 'anthropic-version: 2026-10-21' \
    --aws-sigv4 "aws:amz:$AWS_REGION:aws-external-anthropic" \
    --user "$AWS_ACCESS_KEY_ID:$AWS_SECRET_ACCESS_KEY" \
    -H "x-amz-security-token: $AWS_SESSION_TOKEN" \
    -H "anthropic-workspace-id: $ANTHROPIC_AWS_WORKSPACE_ID"
```

## Example (Google Cloud, Anthropic managed)

```bash
curl https://claude.googleapis.com/v1/projects/$ANTHROPIC_GOOGLE_CLOUD_PROJECT/locations/global/workspaces/$ANTHROPIC_GOOGLE_CLOUD_WORKSPACE_ID/invoke/v1/files \
    -H 'anthropic-version: 2026-10-21' \
    -H "Authorization: Bearer $(gcloud auth application-default print-access-token)"
```

## Example (Microsoft Foundry)

```bash
curl https://$ANTHROPIC_FOUNDRY_RESOURCE.services.ai.azure.com/anthropic/v1/files \
    -H 'anthropic-version: 2026-10-21' \
    -H "api-key: $ANTHROPIC_FOUNDRY_API_KEY"
```