---
title: List Invites
url: https://platform.claude.com/docs/en/api/beta/organization/invites/list
---

# List Invites

**GET** `/v1/organizations/invites`

List the organization's invites.

## Query parameters

- `after_id: optional string`

  ID of the object to use as a cursor for pagination. When provided, returns the page of results immediately after this object.

- `before_id: optional string`

  ID of the object to use as a cursor for pagination. When provided, returns the page of results immediately before this object.

- `email: optional string`

  Filter by the email address the Invite was sent to. Matches the same way as the Users list's `email` filter (normalized, case-insensitive).

  format: email

- `limit: optional number`

  Number of items to return per page.

  Defaults to `20`. Ranges from `1` to `1000`.

  default: 20, minimum: 1, maximum: 1000

- `"roles[]": optional array of string`

  Filter to items whose `role` equals one of the supplied values. Repeatable; values are OR'ed together.

  Accepted values depend on the organization type: Console and API organizations accept `user`, `developer`, `billing`, `admin`, and `claude_code_user`; Claude Enterprise organizations accept `user`, `owner`, `primary_owner`, `membership_admin`, and `managed`.

- `"statuses[]": optional array of "accepted" or "expired" or "pending"`

  Filter by Invite status. Repeatable; values are OR'ed together. Omit to return `pending`, `accepted`, and `expired` Invites alike.

  - `"accepted"`

  - `"expired"`

  - `"pending"`

## Headers

- `"anthropic-version": optional string`

  The version of the Claude API you want to use.

  Read more about versioning and our version history [here](https://platform.claude.com/docs/en/api/versioning?sdk=http).

## Returns

- `data: array of BetaOrganizationInvite`

  - `type: "invite"`

    Object type.

    For Invites, this is always `"invite"`.

    default: invite

  - `id: string`

    ID of the Invite.

  - `accepted_at: string or null`

    RFC 3339 datetime string indicating when the Invite was accepted, or null.

    format: date-time

  - `created_by: BetaOrganizationInviteActor or null`

    Who sent the Invite: a User, a service account, an API key or Anthropic. Null if the sender isn't recorded.

    - `BetaOrganizationInviteUserActor object`

      - `type: "user_actor"`

        Actor type. Always `"user_actor"` for a User.

        default: user_actor

      - `user_id: string`

        ID of the User who sent the Invite.

    - `BetaOrganizationInviteServiceAccountActor object`

      - `type: "service_account_actor"`

        Actor type. Always `"service_account_actor"` for a service account.

        default: service_account_actor

      - `service_account_id: string`

        ID of the service account that sent the Invite.

    - `BetaOrganizationInviteAdminAPIKeyActor object`

      - `type: "admin_api_key_actor"`

        Actor type. Always `"admin_api_key_actor"` for an Admin API key.

        default: admin_api_key_actor

      - `admin_api_key_id: string`

        ID of the Admin API key that sent the Invite.

    - `BetaOrganizationInviteAPIActor object`

      - `type: "api_actor"`

        Actor type. Always `"api_actor"` for an API key.

        default: api_actor

      - `api_key_id: string`

        ID of the API key that sent the Invite.

    - `BetaOrganizationInviteAnthropicActor object`

      - `type: "anthropic_actor"`

        Actor type. Always `"anthropic_actor"` for Anthropic staff.

        default: anthropic_actor

      - `email_address: unknown or null`

        Always null. Anthropic staff aren't named.

  - `email: string`

    Email of the User being invited.

  - `expires_at: string`

    RFC 3339 datetime string indicating when the Invite expires.

    format: date-time

  - `invited_at: string`

    RFC 3339 datetime string indicating when the Invite was created.

    format: date-time

  - `rbac_group_ids: array of string`

    RBAC group IDs recorded on the Invite (Claude Enterprise organizations), to be assigned to the User when the Invite is accepted. `[]` when none.

  - `role: BetaOrganizationRole`

    Organization role of the User.

    - `"admin"`

    - `"billing"`

    - `"claude_code_user"`

    - `"developer"`

    - `"managed"`

    - `"membership_admin"`

    - `"owner"`

    - `"primary_owner"`

    - `"user"`

  - `status: "accepted" or "deleted" or "expired" or "pending"`

    Status of the Invite.

    - `"accepted"`

    - `"deleted"`

    - `"expired"`

    - `"pending"`

- `first_id: string or null`

  First ID in the `data` list. Can be used as the `before_id` for the previous page.

- `has_more: boolean`

  Indicates if there are more results in the requested page direction.

- `last_id: string or null`

  Last ID in the `data` list. Can be used as the `after_id` for the next page.

## Example

```bash
curl https://api.anthropic.com/v1/organizations/invites \
    -H 'anthropic-version: 2026-10-21' \
    -H "Authorization: Bearer $ANTHROPIC_API_KEY"
```

### Response (200)

```json
{
  "data": [
    {
      "id": "invite_015gWxCN9Hfg2QhZwTK7Mdeu",
      "accepted_at": "2019-12-27T18:11:19.117Z",
      "created_by": {
        "type": "user_actor",
        "user_id": "user_01WxYzAbCdEfGhJkMnPqRsTu"
      },
      "email": "user@example.com",
      "expires_at": "2024-11-20T23:58:27.427722Z",
      "invited_at": "2024-10-30T23:58:27.427722Z",
      "rbac_group_ids": [
        "string"
      ],
      "role": "admin",
      "status": "pending",
      "type": "invite"
    }
  ],
  "first_id": "first_id",
  "has_more": true,
  "last_id": "last_id"
}
```