---
title: List Memories (Amazon Bedrock)
url: https://platform.claude.com/docs/en/api/beta/bedrock/memory_stores/memories/list
---

# List Memories (Amazon Bedrock)

**GET** `/anthropic/v1/memory_stores/{memory_store_id}/memories`

List Memories

## Path parameters

- `memory_store_id: string`

  The ID of the memory store to list memories from (`memstore_...`).

## Query parameters

- `depth: optional number`

  How far below `path_prefix` to list. Defaults to `0`, which lists every memory below the prefix.

  Pass `1` to list only the direct children. Deeper memories are then grouped into `memory_prefix` items.

  format: int32, maximum: 1

- `limit: optional number`

  The maximum number of items to return per page, from 1 to 100. Defaults to 20.

  With `view=full`, a page holds at most 20 items. `memory` and `memory_prefix` items both count toward the limit.

  format: int32

- `page: optional string`

  The `next_page` value from a previous response, to get the next page. Omit it to get the first page.

- `path_prefix: optional string`

  Return only memories whose path starts with this prefix, such as `/notes/`. This value appears in request URLs. Do not include secrets or personally identifiable information.

  Omit it to list the whole store. The prefix must end with `/` and matches whole segments, so `/notes/` matches `/notes/todo.md` but not `/notes-archive/todo.md`.

- `view: optional BetaManagedAgentsMemoryView`

  Whether each memory in the response includes `content`. Defaults to `basic`, which sets it to `null`.

  With `full`, a page holds at most 20 items.

  - `"basic"`

    Return the object with `content` set to `null`. The `content_size_bytes` and `content_sha256` fields remain populated, so sync clients can diff without fetching content.

  - `"full"`

    Return the object with `content` populated. On list endpoints, `view=full` caps `limit` at 20.

## Headers

- `"anthropic-version": optional string`

  The version of the Claude API you want to use.

  Read more about versioning and our version history [here](https://platform.claude.com/docs/en/api/versioning?sdk=http).

- `"anthropic-beta": optional array of AnthropicBeta`

  This endpoint is in beta: requests must send `managed-agents-2026-04-01` in this header.

  - `string`

  - `"computer-use-2024-10-22"`

  - `"computer-use-2025-01-24"`

  - `"output-128k-2025-02-19"`

  - `"mcp-client-2025-04-04"`

  - `"mcp-client-2025-11-20"`

  - `"dev-full-thinking-2025-05-14"`

  - `"interleaved-thinking-2025-05-14"`

  - `"code-execution-2025-05-22"`

  - `"context-1m-2025-08-07"`

  - `"context-management-2025-06-27"`

  - `"model-context-window-exceeded-2025-08-26"`

  - `"fast-mode-2026-02-01"`

  - `"output-300k-2026-03-24"`

  - `"user-profiles-2026-03-24"`

  - `"user-profiles-2026-08-18"`

  - `"user-profiles-2026-09-04"`

  - `"advisor-tool-2026-03-01"`

  - `"managed-agents-2026-04-01"`

  - `"dreaming-2026-04-21"`

  - `"thinking-token-count-2026-05-13"`

  - `"server-side-fallback-2026-06-01"`

  - `"server-side-fallback-2026-07-01"`

  - `"fallback-credit-2026-06-01"`

  - `"fallback-credit-2026-07-01"`

  - `"agent-memory-2026-07-22"`

  - `"mid-conversation-tool-changes-2026-07-01"`

  - `"compact-2026-01-12"`

  - `"computer-use-2025-11-24"`

  - `"mcp-tunnels-2026-06-22"`

  - `"structured-outputs-2025-11-13"`

  - `"task-budgets-2026-03-13"`

  - `"thinking-display-updates-2026-08-18"`

  - `"mid-conversation-output-config-2026-07-01"`

  - `"thinking-binding-controls-2026-08-01"`

  - `"mid-conversation-system-clear-at-2026-08-21"`

  - `"compact-2026-09-04"`

  - `"inline-tools-2026-09-15"`

  - `"mcp-client-2026-09-15"`

  - `"ce-plugins-2026-09-01"`

  - `"spend-limit-reads-2026-09-26"`

  - `"telemetry-destinations-2026-08-11"`

  - `"webhooks-2026-10-07"`

  - `"admin-user-sign-out-2026-10-08"`

  - `"message-threads-2026-08-12"`

  - `"analytics-usage-cost-2026-08-24"`

  - `"experimental-claude-tag-2026-10-21"`

  - `"admin-ip-allowlist-2026-10-22"`

  - `"ce-claude-code-managed-settings-2026-10-06"`

  - `"ce-connectors-2026-09-16"`

  - `"ce-project-tags-2026-10-09"`

  - `"efs-2026-10-01"`

  - `"google-managed-data-controls-2026-09-01"`

  - `"mcp-client-2026-11-21"`

  - `"platform-efs-attestation-2026-11-05"`

  - `"resumption-2026-10-08"`

  - `"thinking-display-titles-2026-12-01"`

  - `"user-profiles-billing-2026-10-01"`

## Returns

- `data: optional array of BetaManagedAgentsMemoryListItem`

  One page of results. Each item is either a `memory` object or, when `depth` was set, a `memory_prefix` rollup marker. Items are returned in a stable, server-defined order.

  - `BetaManagedAgentsMemory object`

    A text document at a path inside a memory store.

    `content` is `null` when the response uses `view=basic`. `content_size_bytes` and `content_sha256` are always set, so you can detect changes without fetching the content. To retrieve, update, or delete a memory, pass its ID, which stays the same when its path changes.

    See the [memory guide](https://platform.claude.com/docs/en/managed-agents/memory?sdk=http#view-and-edit-memories) to learn more about working with memories.

    - `type: "memory"`

    - `id: string`

      The unique ID of the memory (`mem_...`). It stays the same when the memory's path changes.

      To retrieve, update, or delete the memory, pass this ID.

    - `content_sha256: string`

      Lowercase hex SHA-256 digest of the UTF-8 `content` bytes (64 characters). The server applies no normalization, so clients can compute the same hash locally for staleness checks and as the value for a `content_sha256` precondition on update. Always populated, regardless of `view`.

    - `content_size_bytes: number`

      The size of the memory's `content` in UTF-8 bytes. It is set regardless of `view`.

      format: int32

    - `created_at: string`

      When this memory was created, in RFC 3339 format.

      format: date-time

    - `memory_store_id: string`

      ID of the memory store this memory belongs to (a `memstore_...` value).

    - `memory_version_id: string`

      The ID of the memory version that holds the memory's current content (`memver_...`).

      Memory versions don't have a flag that marks the latest one. Compare their IDs with this field instead.

      See the [memory guide](https://platform.claude.com/docs/en/managed-agents/memory?sdk=http#audit-memory-changes) to learn more about memory versions.

    - `path: string`

      Hierarchical path of the memory within the store, e.g. `/projects/foo/notes.md`. Always starts with `/`. Paths are case-sensitive and unique within a store. Maximum 1,024 bytes.

    - `updated_at: string`

      When the memory was last changed, in RFC 3339.

      To find out who made the change, look at `created_by` on the memory version that `memory_version_id` references.

      format: date-time

    - `content: optional string or null`

      The memory's UTF-8 text content, or `null` when the response uses `view=basic`.

      The maximum size is 100 kB (102,400 bytes).

  - `BetaManagedAgentsMemoryPrefix object`

    A directory marker that [List Memories](https://platform.claude.com/docs/en/api/beta/memory_stores/memories/list?sdk=http) returns instead of the memories below the requested `depth`.

    It stands for one or more memories whose paths start with `path`. It isn't a stored object and doesn't have an ID. Each marker counts toward the page `limit`.

    - `type: "memory_prefix"`

    - `path: string`

      The rolled-up path prefix, including a trailing `/` (e.g. `/projects/foo/`). Pass this value as `path_prefix` on a subsequent list call to drill into the directory.

- `next_page: optional string or null`

  The value to pass as `page` to get the next page, or `null` if there are no more results.

## Example

```bash
curl https://bedrock.$AWS_REGION.amazonaws.com/anthropic/v1/memory_stores/$MEMORY_STORE_ID/memories \
    -H 'anthropic-version: 2026-10-21' \
    -H 'anthropic-beta: managed-agents-2026-04-01' \
    --aws-sigv4 "aws:amz:$AWS_REGION:bedrock" \
    --user "$AWS_ACCESS_KEY_ID:$AWS_SECRET_ACCESS_KEY" \
    -H "x-amz-security-token: $AWS_SESSION_TOKEN"
```

### Response (200)

```json
{
  "data": [
    {
      "id": "mem_011CZkZ9X2dpNyB6YbtxvB6e",
      "content_sha256": "ba7936d94c84d948a2232088f78228f175df6a8353b2d5bc9228eee5794a0024",
      "content_size_bytes": 28,
      "created_at": "2026-03-15T10:00:00Z",
      "memory_store_id": "memstore_01Wf3kQ8tZxB2mVr7HcJ4aNd",
      "memory_version_id": "memver_011CZkZBJq5dWxk9fVLNcPht",
      "path": "/preferences/formatting.md",
      "type": "memory",
      "updated_at": "2026-03-15T10:00:00Z",
      "content": null
    }
  ],
  "next_page": "page_MjAyNS0wNS0xNFQwMDowMDowMFo="
}
```