---
title: List Memories
url: https://platform.claude.com/docs/en/api/beta/memory_stores/memories/list
---

# List Memories

See the [Amazon Bedrock version](/docs/en/api/http/beta/bedrock/memory_stores/memories/list.md) of this page.

**GET** `/v1/memory_stores/{memory_store_id}/memories`

List Memories

## Path parameters

- `memory_store_id: string`

  The ID of the memory store to list memories from (`memstore_...`).

## Query parameters

- `depth: optional number`

  How far below `path_prefix` to list. Defaults to `0`, which lists every memory below the prefix.

  Pass `1` to list only the direct children. Deeper memories are then grouped into `memory_prefix` items.

  format: int32, maximum: 1

- `limit: optional number`

  The maximum number of items to return per page, from 1 to 100. Defaults to 20.

  With `view=full`, a page holds at most 20 items. `memory` and `memory_prefix` items both count toward the limit.

  format: int32

- `page: optional string`

  The `next_page` value from a previous response, to get the next page. Omit it to get the first page.

- `path_prefix: optional string`

  Return only memories whose path starts with this prefix, such as `/notes/`. This value appears in request URLs. Do not include secrets or personally identifiable information.

  Omit it to list the whole store. The prefix must end with `/` and matches whole segments, so `/notes/` matches `/notes/todo.md` but not `/notes-archive/todo.md`.

- `view: optional BetaManagedAgentsMemoryView`

  Whether each memory in the response includes `content`. Defaults to `basic`, which sets it to `null`.

  With `full`, a page holds at most 20 items.

  - `"basic"`

    Return the object with `content` set to `null`. The `content_size_bytes` and `content_sha256` fields remain populated, so sync clients can diff without fetching content.

  - `"full"`

    Return the object with `content` populated. On list endpoints, `view=full` caps `limit` at 20.

## Headers

- `"anthropic-version": optional string`

  The version of the Claude API you want to use.

  Read more about versioning and our version history [here](https://platform.claude.com/docs/en/api/versioning?sdk=http).

- `"anthropic-beta": optional array of AnthropicBeta`

  This endpoint is in beta: requests must send `agent-memory-2026-07-22` or `managed-agents-2026-04-01` in this header.

  - `string`

  - `"computer-use-2024-10-22"`

  - `"computer-use-2025-01-24"`

  - `"output-128k-2025-02-19"`

  - `"mcp-client-2025-04-04"`

  - `"mcp-client-2025-11-20"`

  - `"dev-full-thinking-2025-05-14"`

  - `"interleaved-thinking-2025-05-14"`

  - `"code-execution-2025-05-22"`

  - `"context-1m-2025-08-07"`

  - `"context-management-2025-06-27"`

  - `"model-context-window-exceeded-2025-08-26"`

  - `"fast-mode-2026-02-01"`

  - `"output-300k-2026-03-24"`

  - `"user-profiles-2026-03-24"`

  - `"user-profiles-2026-08-18"`

  - `"user-profiles-2026-09-04"`

  - `"advisor-tool-2026-03-01"`

  - `"managed-agents-2026-04-01"`

  - `"dreaming-2026-04-21"`

  - `"thinking-token-count-2026-05-13"`

  - `"server-side-fallback-2026-06-01"`

  - `"server-side-fallback-2026-07-01"`

  - `"fallback-credit-2026-06-01"`

  - `"fallback-credit-2026-07-01"`

  - `"agent-memory-2026-07-22"`

  - `"mid-conversation-tool-changes-2026-07-01"`

  - `"compact-2026-01-12"`

  - `"computer-use-2025-11-24"`

  - `"mcp-tunnels-2026-06-22"`

  - `"structured-outputs-2025-11-13"`

  - `"task-budgets-2026-03-13"`

  - `"thinking-display-updates-2026-08-18"`

  - `"mid-conversation-output-config-2026-07-01"`

  - `"thinking-binding-controls-2026-08-01"`

  - `"mid-conversation-system-clear-at-2026-08-21"`

  - `"compact-2026-09-04"`

  - `"inline-tools-2026-09-15"`

  - `"mcp-client-2026-09-15"`

  - `"ce-plugins-2026-09-01"`

  - `"spend-limit-reads-2026-09-26"`

  - `"telemetry-destinations-2026-08-11"`

  - `"webhooks-2026-10-07"`

  - `"admin-user-sign-out-2026-10-08"`

  - `"message-threads-2026-08-12"`

  - `"analytics-usage-cost-2026-08-24"`

  - `"experimental-claude-tag-2026-10-21"`

  - `"admin-ip-allowlist-2026-10-22"`

  - `"ce-claude-code-managed-settings-2026-10-06"`

  - `"ce-connectors-2026-09-16"`

  - `"ce-project-tags-2026-10-09"`

  - `"efs-2026-10-01"`

  - `"google-managed-data-controls-2026-09-01"`

  - `"mcp-client-2026-11-21"`

  - `"platform-efs-attestation-2026-11-05"`

  - `"resumption-2026-10-08"`

  - `"thinking-display-titles-2026-12-01"`

  - `"user-profiles-billing-2026-10-01"`

- `"anthropic-workspace-id": optional string`

  Optional header to select the Workspace for this request. The value is a Workspace ID (for example, `wrkspc_011CZkZaBF1tNoB5wlCeusgy`).

  Only needed for credentials that can act on more than one Workspace. A credential that belongs to a specific Workspace may omit it; if sent, it must match that Workspace.

## Returns

- `data: optional array of BetaManagedAgentsMemoryListItem`

  One page of results. Each item is either a `memory` object or, when `depth` was set, a `memory_prefix` rollup marker. Items are returned in a stable, server-defined order.

  - `BetaManagedAgentsMemory object`

    A text document at a path inside a memory store.

    `content` is `null` when the response uses `view=basic`. `content_size_bytes` and `content_sha256` are always set, so you can detect changes without fetching the content. To retrieve, update, or delete a memory, pass its ID, which stays the same when its path changes.

    See the [memory guide](https://platform.claude.com/docs/en/managed-agents/memory?sdk=http#view-and-edit-memories) to learn more about working with memories.

    - `type: "memory"`

    - `id: string`

      The unique ID of the memory (`mem_...`). It stays the same when the memory's path changes.

      To retrieve, update, or delete the memory, pass this ID.

    - `content_sha256: string`

      Lowercase hex SHA-256 digest of the UTF-8 `content` bytes (64 characters). The server applies no normalization, so clients can compute the same hash locally for staleness checks and as the value for a `content_sha256` precondition on update. Always populated, regardless of `view`.

    - `content_size_bytes: number`

      The size of the memory's `content` in UTF-8 bytes. It is set regardless of `view`.

      format: int32

    - `created_at: string`

      When this memory was created, in RFC 3339 format.

      format: date-time

    - `memory_store_id: string`

      ID of the memory store this memory belongs to (a `memstore_...` value).

    - `memory_version_id: string`

      The ID of the memory version that holds the memory's current content (`memver_...`).

      Memory versions don't have a flag that marks the latest one. Compare their IDs with this field instead.

      See the [memory guide](https://platform.claude.com/docs/en/managed-agents/memory?sdk=http#audit-memory-changes) to learn more about memory versions.

    - `path: string`

      Hierarchical path of the memory within the store, e.g. `/projects/foo/notes.md`. Always starts with `/`. Paths are case-sensitive and unique within a store. Maximum 1,024 bytes.

    - `updated_at: string`

      When the memory was last changed, in RFC 3339.

      To find out who made the change, look at `created_by` on the memory version that `memory_version_id` references.

      format: date-time

    - `content: optional string or null`

      The memory's UTF-8 text content, or `null` when the response uses `view=basic`.

      The maximum size is 100 kB (102,400 bytes).

  - `BetaManagedAgentsMemoryPrefix object`

    A directory marker that [List Memories](https://platform.claude.com/docs/en/api/beta/memory_stores/memories/list?sdk=http) returns instead of the memories below the requested `depth`.

    It stands for one or more memories whose paths start with `path`. It isn't a stored object and doesn't have an ID. Each marker counts toward the page `limit`.

    - `type: "memory_prefix"`

    - `path: string`

      The rolled-up path prefix, including a trailing `/` (e.g. `/projects/foo/`). Pass this value as `path_prefix` on a subsequent list call to drill into the directory.

- `next_page: optional string or null`

  The value to pass as `page` to get the next page, or `null` if there are no more results.

## Example

```bash
curl https://api.anthropic.com/v1/memory_stores/$MEMORY_STORE_ID/memories \
    -H 'anthropic-version: 2026-10-21' \
    -H 'anthropic-beta: agent-memory-2026-07-22' \
    -H "Authorization: Bearer $ANTHROPIC_API_KEY"
```

### Response (200)

```json
{
  "data": [
    {
      "id": "mem_011CZkZ9X2dpNyB6YbtxvB6e",
      "content_sha256": "ba7936d94c84d948a2232088f78228f175df6a8353b2d5bc9228eee5794a0024",
      "content_size_bytes": 28,
      "created_at": "2026-03-15T10:00:00Z",
      "memory_store_id": "memstore_01Wf3kQ8tZxB2mVr7HcJ4aNd",
      "memory_version_id": "memver_011CZkZBJq5dWxk9fVLNcPht",
      "path": "/preferences/formatting.md",
      "type": "memory",
      "updated_at": "2026-03-15T10:00:00Z",
      "content": null
    }
  ],
  "next_page": "page_MjAyNS0wNS0xNFQwMDowMDowMFo="
}
```

## Example (Claude Platform on AWS)

```bash
curl https://aws-external-anthropic.$AWS_REGION.api.aws/v1/memory_stores/$MEMORY_STORE_ID/memories \
    -H 'anthropic-version: 2026-10-21' \
    -H 'anthropic-beta: agent-memory-2026-07-22' \
    --aws-sigv4 "aws:amz:$AWS_REGION:aws-external-anthropic" \
    --user "$AWS_ACCESS_KEY_ID:$AWS_SECRET_ACCESS_KEY" \
    -H "x-amz-security-token: $AWS_SESSION_TOKEN" \
    -H "anthropic-workspace-id: $ANTHROPIC_AWS_WORKSPACE_ID"
```

## Example (Google Cloud, Anthropic managed)

```bash
curl https://claude.googleapis.com/v1/projects/$ANTHROPIC_GOOGLE_CLOUD_PROJECT/locations/global/workspaces/$ANTHROPIC_GOOGLE_CLOUD_WORKSPACE_ID/invoke/v1/memory_stores/$MEMORY_STORE_ID/memories \
    -H 'anthropic-version: 2026-10-21' \
    -H 'anthropic-beta: agent-memory-2026-07-22' \
    -H "Authorization: Bearer $(gcloud auth application-default print-access-token)"
```