---
title: List Memory Stores (Amazon Bedrock)
url: https://platform.claude.com/docs/en/api/beta/bedrock/memory_stores/list
---

# List Memory Stores (Amazon Bedrock)

**GET** `/anthropic/v1/memory_stores`

List Memory Stores

## Query parameters

- `"created_at[gte]": optional string`

  Return only memory stores created at or after this time (inclusive).

  format: date-time

- `"created_at[lte]": optional string`

  Return only memory stores created at or before this time.

  format: date-time

- `created_by_me: optional boolean`

  When true, returns only memory stores that the caller created. Default: false.

- `include_archived: optional boolean`

  Include archived stores in results. Defaults to false.

- `limit: optional number`

  Maximum number of stores to return per page. Default 20, maximum 100.

  format: int32, maximum: 100

- `page: optional string`

  Opaque pagination cursor from a previous response. It doesn't carry filters: resend them with every request.

## Headers

- `"anthropic-version": optional string`

  The version of the Claude API you want to use.

  Read more about versioning and our version history [here](https://platform.claude.com/docs/en/api/versioning?sdk=http).

- `"anthropic-beta": optional array of AnthropicBeta`

  This endpoint is in beta: requests must send `managed-agents-2026-04-01` in this header.

  - `string`

  - `"computer-use-2024-10-22"`

  - `"computer-use-2025-01-24"`

  - `"output-128k-2025-02-19"`

  - `"mcp-client-2025-04-04"`

  - `"mcp-client-2025-11-20"`

  - `"dev-full-thinking-2025-05-14"`

  - `"interleaved-thinking-2025-05-14"`

  - `"code-execution-2025-05-22"`

  - `"context-1m-2025-08-07"`

  - `"context-management-2025-06-27"`

  - `"model-context-window-exceeded-2025-08-26"`

  - `"fast-mode-2026-02-01"`

  - `"output-300k-2026-03-24"`

  - `"user-profiles-2026-03-24"`

  - `"user-profiles-2026-08-18"`

  - `"user-profiles-2026-09-04"`

  - `"advisor-tool-2026-03-01"`

  - `"managed-agents-2026-04-01"`

  - `"dreaming-2026-04-21"`

  - `"thinking-token-count-2026-05-13"`

  - `"server-side-fallback-2026-06-01"`

  - `"server-side-fallback-2026-07-01"`

  - `"fallback-credit-2026-06-01"`

  - `"fallback-credit-2026-07-01"`

  - `"agent-memory-2026-07-22"`

  - `"mid-conversation-tool-changes-2026-07-01"`

  - `"compact-2026-01-12"`

  - `"computer-use-2025-11-24"`

  - `"mcp-tunnels-2026-06-22"`

  - `"structured-outputs-2025-11-13"`

  - `"task-budgets-2026-03-13"`

  - `"thinking-display-updates-2026-08-18"`

  - `"mid-conversation-output-config-2026-07-01"`

  - `"thinking-binding-controls-2026-08-01"`

  - `"mid-conversation-system-clear-at-2026-08-21"`

  - `"compact-2026-09-04"`

  - `"inline-tools-2026-09-15"`

  - `"mcp-client-2026-09-15"`

  - `"ce-plugins-2026-09-01"`

  - `"spend-limit-reads-2026-09-26"`

  - `"telemetry-destinations-2026-08-11"`

  - `"webhooks-2026-10-07"`

  - `"admin-user-sign-out-2026-10-08"`

  - `"message-threads-2026-08-12"`

  - `"analytics-usage-cost-2026-08-24"`

  - `"experimental-claude-tag-2026-10-21"`

  - `"admin-ip-allowlist-2026-10-22"`

  - `"ce-claude-code-managed-settings-2026-10-06"`

  - `"ce-connectors-2026-09-16"`

  - `"ce-project-tags-2026-10-09"`

  - `"efs-2026-10-01"`

  - `"google-managed-data-controls-2026-09-01"`

  - `"mcp-client-2026-11-21"`

  - `"platform-efs-attestation-2026-11-05"`

  - `"resumption-2026-10-08"`

  - `"thinking-display-titles-2026-12-01"`

  - `"user-profiles-billing-2026-10-01"`

## Returns

- `data: array of BetaManagedAgentsBedrockMemoryStoreListItem`

  Memory stores on this page, newest first.

  - `type: "memory_store"`

  - `id: string`

    The unique ID of the memory store (`memstore_...`). Use it to attach the store to a session.

    pattern: ^memstore_(local_)?[0-9A-Za-z]{24}$

  - `archived_at: string or null`

    When the memory store was archived. Null if it hasn't been.

    format: date-time

  - `created_at: string`

    When the memory store was created.

    format: date-time

  - `created_by_me: boolean`

    True when the caller that made this list request created the memory store. Otherwise false.

  - `name: string`

    Human-readable name for the store.

  - `resource_arn: string or null`

    ARN of the memory store itself, not of an IAM role. It never changes. Null for a store that was created without one.

    maxLength: 512

  - `updated_at: string`

    When the memory store was last changed. Archiving the store sets it too, the first time only.

    format: date-time

- `next_page: string or null`

  Opaque cursor for the next page, or `null` if there are no more results.

  pattern: ^page_[A-Za-z0-9_-]+$

## Example

```bash
curl https://bedrock.$AWS_REGION.amazonaws.com/anthropic/v1/memory_stores \
    -H 'anthropic-version: 2026-10-21' \
    -H 'anthropic-beta: managed-agents-2026-04-01' \
    --aws-sigv4 "aws:amz:$AWS_REGION:bedrock" \
    --user "$AWS_ACCESS_KEY_ID:$AWS_SECRET_ACCESS_KEY" \
    -H "x-amz-security-token: $AWS_SESSION_TOKEN"
```

### Response (200)

```json
{
  "data": [
    {
      "id": "memstore_01Wf3kQ8tZxB2mVr7HcJ4aNd",
      "archived_at": null,
      "created_at": "2026-03-15T10:00:00Z",
      "created_by_me": true,
      "name": "User Preferences",
      "resource_arn": null,
      "type": "memory_store",
      "updated_at": "2026-03-15T10:00:00Z"
    }
  ],
  "next_page": "page_N"
}
```