---
title: List Memory Stores
url: https://platform.claude.com/docs/en/api/beta/memory_stores/list
---

# List Memory Stores

See the [Amazon Bedrock version](/docs/en/api/http/beta/bedrock/memory_stores/list.md) of this page.

**GET** `/v1/memory_stores`

List Memory Stores

## Query parameters

- `"created_at[gte]": optional string`

  Return only memory stores created at or after this time (inclusive).

  format: date-time

- `"created_at[lte]": optional string`

  Return only memory stores created at or before this time (inclusive).

  format: date-time

- `include_archived: optional boolean`

  When `true`, archived stores are included in the results. Defaults to `false` (archived stores are excluded).

- `limit: optional number`

  Maximum number of stores to return per page. Must be between 1 and 100. Defaults to 20 when omitted.

  format: int32, maximum: 100

- `page: optional string`

  The `next_page` value from a previous response, to get the next page. Omit it to get the first page.

## Headers

- `"anthropic-version": optional string`

  The version of the Claude API you want to use.

  Read more about versioning and our version history [here](https://platform.claude.com/docs/en/api/versioning?sdk=http).

- `"anthropic-beta": optional array of AnthropicBeta`

  This endpoint is in beta: requests must send `agent-memory-2026-07-22` or `managed-agents-2026-04-01` in this header.

  - `string`

  - `"computer-use-2024-10-22"`

  - `"computer-use-2025-01-24"`

  - `"output-128k-2025-02-19"`

  - `"mcp-client-2025-04-04"`

  - `"mcp-client-2025-11-20"`

  - `"dev-full-thinking-2025-05-14"`

  - `"interleaved-thinking-2025-05-14"`

  - `"code-execution-2025-05-22"`

  - `"context-1m-2025-08-07"`

  - `"context-management-2025-06-27"`

  - `"model-context-window-exceeded-2025-08-26"`

  - `"fast-mode-2026-02-01"`

  - `"output-300k-2026-03-24"`

  - `"user-profiles-2026-03-24"`

  - `"user-profiles-2026-08-18"`

  - `"user-profiles-2026-09-04"`

  - `"advisor-tool-2026-03-01"`

  - `"managed-agents-2026-04-01"`

  - `"dreaming-2026-04-21"`

  - `"thinking-token-count-2026-05-13"`

  - `"server-side-fallback-2026-06-01"`

  - `"server-side-fallback-2026-07-01"`

  - `"fallback-credit-2026-06-01"`

  - `"fallback-credit-2026-07-01"`

  - `"agent-memory-2026-07-22"`

  - `"mid-conversation-tool-changes-2026-07-01"`

  - `"compact-2026-01-12"`

  - `"computer-use-2025-11-24"`

  - `"mcp-tunnels-2026-06-22"`

  - `"structured-outputs-2025-11-13"`

  - `"task-budgets-2026-03-13"`

  - `"thinking-display-updates-2026-08-18"`

  - `"mid-conversation-output-config-2026-07-01"`

  - `"thinking-binding-controls-2026-08-01"`

  - `"mid-conversation-system-clear-at-2026-08-21"`

  - `"compact-2026-09-04"`

  - `"inline-tools-2026-09-15"`

  - `"mcp-client-2026-09-15"`

  - `"ce-plugins-2026-09-01"`

  - `"spend-limit-reads-2026-09-26"`

  - `"telemetry-destinations-2026-08-11"`

  - `"webhooks-2026-10-07"`

  - `"admin-user-sign-out-2026-10-08"`

  - `"message-threads-2026-08-12"`

  - `"analytics-usage-cost-2026-08-24"`

  - `"experimental-claude-tag-2026-10-21"`

  - `"admin-ip-allowlist-2026-10-22"`

  - `"ce-claude-code-managed-settings-2026-10-06"`

  - `"ce-connectors-2026-09-16"`

  - `"ce-project-tags-2026-10-09"`

  - `"efs-2026-10-01"`

  - `"google-managed-data-controls-2026-09-01"`

  - `"mcp-client-2026-11-21"`

  - `"platform-efs-attestation-2026-11-05"`

  - `"resumption-2026-10-08"`

  - `"thinking-display-titles-2026-12-01"`

  - `"user-profiles-billing-2026-10-01"`

- `"anthropic-workspace-id": optional string`

  Optional header to select the Workspace for this request. The value is a Workspace ID (for example, `wrkspc_011CZkZaBF1tNoB5wlCeusgy`).

  Only needed for credentials that can act on more than one Workspace. A credential that belongs to a specific Workspace may omit it; if sent, it must match that Workspace.

## Returns

- `data: optional array of BetaManagedAgentsMemoryStore`

  Memory stores on this page, newest first. Empty when there are no stores matching the filters.

  - `type: "memory_store"`

  - `id: string`

    The unique ID of the memory store (`memstore_...`). Use it to attach the store to a session.

  - `archived_at: string or null`

    When the memory store was archived, in RFC 3339, or `null` if it hasn't been.

    Archiving can't be undone. An archived store can't be attached to new sessions. You can't create or update its memories or update the store. You can still read and delete its memories, redact their versions, and delete the store.

    See the [memory guide](https://platform.claude.com/docs/en/managed-agents/memory?sdk=http#archive-a-store) to learn more about archiving.

    format: date-time

  - `created_at: string`

    When the memory store was created, in RFC 3339.

    format: date-time

  - `description: string`

    Free-text description of what the store contains, up to 1,024 characters. Included in the agent's system prompt when the store is attached, so word it to be useful to the agent. Empty string when unset.

  - `metadata: map[string]`

    Key-value pairs for your own use, such as the end user that the store belongs to.

    A store has at most 16 pairs. Keys are 1 to 64 characters long and values at most 512 characters. You can't filter lists by metadata.

  - `name: string`

    Human-readable name for the store. 1–255 characters. The store's mount-path slug under `/mnt/memory/` is derived from this name.

  - `updated_at: string`

    When the memory store was last changed, in RFC 3339.

    Changing its `name`, `description`, or `metadata` updates it. Archiving the store does too. Changes to the store's memories don't.

    format: date-time

- `next_page: optional string or null`

  The value to pass as `page` to get the next page, or `null` if there are no more results.

## Example

```bash
curl https://api.anthropic.com/v1/memory_stores \
    -H 'anthropic-version: 2026-10-21' \
    -H 'anthropic-beta: agent-memory-2026-07-22' \
    -H "Authorization: Bearer $ANTHROPIC_API_KEY"
```

### Response (200)

```json
{
  "data": [
    {
      "id": "memstore_01Wf3kQ8tZxB2mVr7HcJ4aNd",
      "archived_at": null,
      "created_at": "2026-03-15T10:00:00Z",
      "description": "Per-user preferences and project context.",
      "metadata": {},
      "name": "User Preferences",
      "type": "memory_store",
      "updated_at": "2026-03-15T10:00:00Z"
    }
  ],
  "next_page": "page_MjAyNS0wNS0xNFQwMDowMDowMFo="
}
```

## Example (Claude Platform on AWS)

```bash
curl https://aws-external-anthropic.$AWS_REGION.api.aws/v1/memory_stores \
    -H 'anthropic-version: 2026-10-21' \
    -H 'anthropic-beta: agent-memory-2026-07-22' \
    --aws-sigv4 "aws:amz:$AWS_REGION:aws-external-anthropic" \
    --user "$AWS_ACCESS_KEY_ID:$AWS_SECRET_ACCESS_KEY" \
    -H "x-amz-security-token: $AWS_SESSION_TOKEN" \
    -H "anthropic-workspace-id: $ANTHROPIC_AWS_WORKSPACE_ID"
```

## Example (Google Cloud, Anthropic managed)

```bash
curl https://claude.googleapis.com/v1/projects/$ANTHROPIC_GOOGLE_CLOUD_PROJECT/locations/global/workspaces/$ANTHROPIC_GOOGLE_CLOUD_WORKSPACE_ID/invoke/v1/memory_stores \
    -H 'anthropic-version: 2026-10-21' \
    -H 'anthropic-beta: agent-memory-2026-07-22' \
    -H "Authorization: Bearer $(gcloud auth application-default print-access-token)"
```