---
title: List Memory Versions (Amazon Bedrock)
url: https://platform.claude.com/docs/en/api/beta/bedrock/memory_stores/memory_versions/list
---

# List Memory Versions (Amazon Bedrock)

**GET** `/anthropic/v1/memory_stores/{memory_store_id}/memory_versions`

List Memory Versions

## Path parameters

- `memory_store_id: string`

  The ID of the memory store whose version history to list (`memstore_...`).

## Query parameters

- `"created_at[gte]": optional string`

  Return versions created at or after this time (inclusive).

  format: date-time

- `"created_at[lte]": optional string`

  Return versions created at or before this time (inclusive).

  format: date-time

- `created_by_me: optional boolean`

  When true, returns only versions that the caller wrote through the API. Default: false.

- `limit: optional number`

  The maximum number of versions to return per page, from 1 to 100. Defaults to 20. With `view=full`, a page holds at most 20 versions.

  format: int32

- `memory_id: optional string`

  Return only versions of the memory with this ID (`mem_...`). The filter follows renames and still works after the memory is deleted.

- `operation: optional BetaManagedAgentsMemoryVersionOperation`

  Return only versions that record this kind of change.

  - `"created"`

    The memory was created. The first version in any memory's lineage.

  - `"modified"`

    The memory's `content`, `path`, or both were changed via update. Writes the agent makes through the filesystem mount also appear as `modified`.

  - `"deleted"`

    The memory was deleted. The `content`, `content_size_bytes`, and `content_sha256` fields are `null` on this version. The preceding version, while it is retained, records the deleted content's size and hash.

- `page: optional string`

  Opaque pagination cursor from a previous response.

- `session_id: optional string`

  Return only versions that an agent of the session with this ID wrote.

- `session_thread_id: optional string`

  Return only versions that the agent of the thread with this ID wrote.

- `tool_use_id: optional string`

  Return only the version that the tool call with this `agent.tool_use` event ID appended, if it appended one.

- `view: optional BetaManagedAgentsMemoryView`

  Whether a `memory` or `memory_version` in the response includes its `content`. Defaults to `full` on retrieve operations and to `basic` on list, create, and update operations.

  With `full`, list operations return at most 20 items per page.

  - `"basic"`

    Return the object with `content` set to `null`. The `content_size_bytes` and `content_sha256` fields remain populated, so sync clients can diff without fetching content.

  - `"full"`

    Return the object with `content` populated. On list endpoints, `view=full` caps `limit` at 20.

## Headers

- `"anthropic-version": optional string`

  The version of the Claude API you want to use.

  Read more about versioning and our version history [here](https://platform.claude.com/docs/en/api/versioning?sdk=http).

- `"anthropic-beta": optional array of AnthropicBeta`

  This endpoint is in beta: requests must send `managed-agents-2026-04-01` in this header.

  - `string`

  - `"computer-use-2024-10-22"`

  - `"computer-use-2025-01-24"`

  - `"output-128k-2025-02-19"`

  - `"mcp-client-2025-04-04"`

  - `"mcp-client-2025-11-20"`

  - `"dev-full-thinking-2025-05-14"`

  - `"interleaved-thinking-2025-05-14"`

  - `"code-execution-2025-05-22"`

  - `"context-1m-2025-08-07"`

  - `"context-management-2025-06-27"`

  - `"model-context-window-exceeded-2025-08-26"`

  - `"fast-mode-2026-02-01"`

  - `"output-300k-2026-03-24"`

  - `"user-profiles-2026-03-24"`

  - `"user-profiles-2026-08-18"`

  - `"user-profiles-2026-09-04"`

  - `"advisor-tool-2026-03-01"`

  - `"managed-agents-2026-04-01"`

  - `"dreaming-2026-04-21"`

  - `"thinking-token-count-2026-05-13"`

  - `"server-side-fallback-2026-06-01"`

  - `"server-side-fallback-2026-07-01"`

  - `"fallback-credit-2026-06-01"`

  - `"fallback-credit-2026-07-01"`

  - `"agent-memory-2026-07-22"`

  - `"mid-conversation-tool-changes-2026-07-01"`

  - `"compact-2026-01-12"`

  - `"computer-use-2025-11-24"`

  - `"mcp-tunnels-2026-06-22"`

  - `"structured-outputs-2025-11-13"`

  - `"task-budgets-2026-03-13"`

  - `"thinking-display-updates-2026-08-18"`

  - `"mid-conversation-output-config-2026-07-01"`

  - `"thinking-binding-controls-2026-08-01"`

  - `"mid-conversation-system-clear-at-2026-08-21"`

  - `"compact-2026-09-04"`

  - `"inline-tools-2026-09-15"`

  - `"mcp-client-2026-09-15"`

  - `"ce-plugins-2026-09-01"`

  - `"spend-limit-reads-2026-09-26"`

  - `"telemetry-destinations-2026-08-11"`

  - `"webhooks-2026-10-07"`

  - `"admin-user-sign-out-2026-10-08"`

  - `"message-threads-2026-08-12"`

  - `"analytics-usage-cost-2026-08-24"`

  - `"experimental-claude-tag-2026-10-21"`

  - `"admin-ip-allowlist-2026-10-22"`

  - `"ce-claude-code-managed-settings-2026-10-06"`

  - `"ce-connectors-2026-09-16"`

  - `"ce-project-tags-2026-10-09"`

  - `"efs-2026-10-01"`

  - `"google-managed-data-controls-2026-09-01"`

  - `"mcp-client-2026-11-21"`

  - `"platform-efs-attestation-2026-11-05"`

  - `"resumption-2026-10-08"`

  - `"thinking-display-titles-2026-12-01"`

  - `"user-profiles-billing-2026-10-01"`

## Returns

- `data: array of BetaManagedAgentsBedrockMemoryVersion`

  Memory versions on this page, newest first.

  - `type: "memory_version"`

  - `id: string`

    Unique identifier for this version (a `memver_...` value).

    pattern: ^memver_(local_)?[0-9A-Za-z]{24}$

  - `content: string or null`

    The memory's UTF-8 text content as of this version. `null` when `view=basic`, when `operation` is `deleted`, or when redacted.

  - `content_sha256: string or null`

    Lowercase hex SHA-256 digest of `content` as of this version (64 characters). `null` when `operation` is `deleted` or when redacted.

  - `content_size_bytes: number or null`

    Size of `content` in bytes as of this version. `null` when `operation` is `deleted` or when redacted.

    format: int32

  - `created_at: string`

    When this version was written.

    format: date-time

  - `created_by: BetaManagedAgentsBedrockMemoryActor`

    Who made this change to the memory. Redacting the version doesn't change this field.

    - `BetaManagedAgentsBedrockSessionActor object`

      A write that an agent made through a memory tool.

      - `type: "session_actor"`

      - `session_id: string`

        ID of the session (`sesn_...`).

      - `session_thread_id: string`

        ID of the thread whose agent made the call (`sthr_...`).

        pattern: ^sthr_(local_)?01[1-9A-HJ-NP-Za-km-z]{22}$

      - `tool_use_id: string`

        The `id` of the call's `agent.tool_use` event (`sevt_...`).

        pattern: ^sevt_(local_)?01[1-9A-HJ-NP-Za-km-z]{22}$

    - `BetaManagedAgentsPersonActor object`

      A person who signed in through an identity provider.

      - `type: "person_actor"`

      - `issuer: string`

        The person's identity provider.

        maxLength: 512

      - `subject: string`

        The person's subject at that identity provider.

        maxLength: 1024

    - `BetaManagedAgentsRoleActor object`

      An IAM role.

      - `type: "role_actor"`

      - `arn: string`

        The IAM role's ARN.

        maxLength: 768

      - `role_id: string`

        The IAM role's unique ID.

        maxLength: 128

    - `BetaManagedAgentsIAMUserActor object`

      An IAM user.

      - `type: "iam_user_actor"`

      - `arn: string`

        The IAM user's ARN at the time of the request. Renaming the user changes its ARN and not its ID.

        maxLength: 768

      - `iam_user_id: string`

        The IAM user's unique ID.

        maxLength: 128

    - `BetaManagedAgentsRootUserActor object`

      The root user of an AWS account.

      - `type: "root_user_actor"`

      - `arn: string`

        The root user's ARN.

        maxLength: 768

  - `memory_id: string`

    The ID of the memory that this version belongs to (`mem_...`). It stays valid as a filter after the memory is deleted.

    pattern: ^mem_(local_)?[0-9A-Za-z]{24}$

  - `memory_store_id: string`

    ID of the memory store this version belongs to (a `memstore_...` value).

    pattern: ^memstore_(local_)?[0-9A-Za-z]{24}$

  - `operation: BetaManagedAgentsMemoryVersionOperation`

    The kind of change this version records: `created`, `modified`, or `deleted`.

    - `"created"`

      The memory was created. The first version in any memory's lineage.

    - `"modified"`

      The memory's `content`, `path`, or both were changed via update. Writes the agent makes through the filesystem mount also appear as `modified`.

    - `"deleted"`

      The memory was deleted. The `content`, `content_size_bytes`, and `content_sha256` fields are `null` on this version. The preceding version, while it is retained, records the deleted content's size and hash.

  - `path: string or null`

    The memory's path at the time of this write. `null` when redacted.

  - `redacted_at: string or null`

    When the version was redacted, or `null` if it hasn't been.

    format: date-time

  - `redacted_by: BetaManagedAgentsCallerIdentity or null`

    The caller that redacted this version, or `null` if it has not been redacted. Never a session: no memory tool redacts.

    - `BetaManagedAgentsPersonActor object`

      A person who signed in through an identity provider.

    - `BetaManagedAgentsRoleActor object`

      An IAM role.

    - `BetaManagedAgentsIAMUserActor object`

      An IAM user.

    - `BetaManagedAgentsRootUserActor object`

      The root user of an AWS account.

- `next_page: string or null`

  Opaque cursor for the next page, or `null` if there are no more results.

  pattern: ^page_[A-Za-z0-9_-]+$

## Example

```bash
curl https://bedrock.$AWS_REGION.amazonaws.com/anthropic/v1/memory_stores/$MEMORY_STORE_ID/memory_versions \
    -H 'anthropic-version: 2026-10-21' \
    -H 'anthropic-beta: managed-agents-2026-04-01' \
    --aws-sigv4 "aws:amz:$AWS_REGION:bedrock" \
    --user "$AWS_ACCESS_KEY_ID:$AWS_SECRET_ACCESS_KEY" \
    -H "x-amz-security-token: $AWS_SESSION_TOKEN"
```

### Response (200)

```json
{
  "data": [
    {
      "id": "memver_011CZkZBJq5dWxk9fVLNcPht",
      "content": null,
      "content_sha256": "ba7936d94c84d948a2232088f78228f175df6a8353b2d5bc9228eee5794a0024",
      "content_size_bytes": 28,
      "created_at": "2026-03-15T10:00:00Z",
      "created_by": {
        "session_id": "sesn_011CZkZAtmR3yMPDzynEDxu7",
        "session_thread_id": "sthr_011CZkZVWa6oJjw1rgXZpnBt",
        "tool_use_id": "sevt_011CZkZHLu7fYzm1hXNPeRjv",
        "type": "session_actor"
      },
      "memory_id": "mem_011CZkZ9X2dpNyB6YbtxvB6e",
      "memory_store_id": "memstore_01Wf3kQ8tZxB2mVr7HcJ4aNd",
      "operation": "created",
      "path": "/preferences/formatting.md",
      "redacted_at": null,
      "redacted_by": null,
      "type": "memory_version"
    }
  ],
  "next_page": "page_N"
}
```