---
title: List Memory Versions
url: https://platform.claude.com/docs/en/api/beta/memory_stores/memory_versions/list
---

# List Memory Versions

See the [Amazon Bedrock version](/docs/en/api/http/beta/bedrock/memory_stores/memory_versions/list.md) of this page.

**GET** `/v1/memory_stores/{memory_store_id}/memory_versions`

List Memory Versions

## Path parameters

- `memory_store_id: string`

  The ID of the memory store whose version history to list (`memstore_...`).

## Query parameters

- `api_key_id: optional string`

  Return only versions written with the API key that has this ID.

- `"created_at[gte]": optional string`

  Return versions created at or after this time (inclusive).

  format: date-time

- `"created_at[lte]": optional string`

  Return versions created at or before this time (inclusive).

  format: date-time

- `limit: optional number`

  The maximum number of versions to return per page, from 1 to 100. Defaults to 20.

  With `view=full`, a page holds at most 20 versions.

  format: int32, maximum: 100

- `memory_id: optional string`

  Return only versions of the memory with this ID (`mem_...`).

  The filter still works after the memory is deleted. While that memory's versions are retained, the results include the version whose `operation` is `deleted`.

- `operation: optional BetaManagedAgentsMemoryVersionOperation`

  Return only versions that record this kind of change.

  - `"created"`

    The memory was created. The first version in any memory's lineage.

  - `"modified"`

    The memory's `content`, `path`, or both were changed via update. Writes the agent makes through the filesystem mount also appear as `modified`.

  - `"deleted"`

    The memory was deleted. The `content`, `content_size_bytes`, and `content_sha256` fields are `null` on this version. The preceding version, while it is retained, records the deleted content's size and hash.

- `page: optional string`

  The `next_page` value from a previous response, to get the next page. Omit it to get the first page.

- `service_account_id: optional string`

  Return only versions written by the service account with this ID (`svac_...`).

- `session_id: optional string`

  Return only versions written by the session with this ID.

- `view: optional BetaManagedAgentsMemoryView`

  Whether a `memory` or `memory_version` in the response includes its `content`. Defaults to `full` on retrieve operations and to `basic` on list, create, and update operations.

  With `full`, list operations return at most 20 items per page.

  - `"basic"`

    Return the object with `content` set to `null`. The `content_size_bytes` and `content_sha256` fields remain populated, so sync clients can diff without fetching content.

  - `"full"`

    Return the object with `content` populated. On list endpoints, `view=full` caps `limit` at 20.

## Headers

- `"anthropic-version": optional string`

  The version of the Claude API you want to use.

  Read more about versioning and our version history [here](https://platform.claude.com/docs/en/api/versioning?sdk=http).

- `"anthropic-beta": optional array of AnthropicBeta`

  This endpoint is in beta: requests must send `agent-memory-2026-07-22` or `managed-agents-2026-04-01` in this header.

  - `string`

  - `"computer-use-2024-10-22"`

  - `"computer-use-2025-01-24"`

  - `"output-128k-2025-02-19"`

  - `"mcp-client-2025-04-04"`

  - `"mcp-client-2025-11-20"`

  - `"dev-full-thinking-2025-05-14"`

  - `"interleaved-thinking-2025-05-14"`

  - `"code-execution-2025-05-22"`

  - `"context-1m-2025-08-07"`

  - `"context-management-2025-06-27"`

  - `"model-context-window-exceeded-2025-08-26"`

  - `"fast-mode-2026-02-01"`

  - `"output-300k-2026-03-24"`

  - `"user-profiles-2026-03-24"`

  - `"user-profiles-2026-08-18"`

  - `"user-profiles-2026-09-04"`

  - `"advisor-tool-2026-03-01"`

  - `"managed-agents-2026-04-01"`

  - `"dreaming-2026-04-21"`

  - `"thinking-token-count-2026-05-13"`

  - `"server-side-fallback-2026-06-01"`

  - `"server-side-fallback-2026-07-01"`

  - `"fallback-credit-2026-06-01"`

  - `"fallback-credit-2026-07-01"`

  - `"agent-memory-2026-07-22"`

  - `"mid-conversation-tool-changes-2026-07-01"`

  - `"compact-2026-01-12"`

  - `"computer-use-2025-11-24"`

  - `"mcp-tunnels-2026-06-22"`

  - `"structured-outputs-2025-11-13"`

  - `"task-budgets-2026-03-13"`

  - `"thinking-display-updates-2026-08-18"`

  - `"mid-conversation-output-config-2026-07-01"`

  - `"thinking-binding-controls-2026-08-01"`

  - `"mid-conversation-system-clear-at-2026-08-21"`

  - `"compact-2026-09-04"`

  - `"inline-tools-2026-09-15"`

  - `"mcp-client-2026-09-15"`

  - `"ce-plugins-2026-09-01"`

  - `"spend-limit-reads-2026-09-26"`

  - `"telemetry-destinations-2026-08-11"`

  - `"webhooks-2026-10-07"`

  - `"admin-user-sign-out-2026-10-08"`

  - `"message-threads-2026-08-12"`

  - `"analytics-usage-cost-2026-08-24"`

  - `"experimental-claude-tag-2026-10-21"`

  - `"admin-ip-allowlist-2026-10-22"`

  - `"ce-claude-code-managed-settings-2026-10-06"`

  - `"ce-connectors-2026-09-16"`

  - `"ce-project-tags-2026-10-09"`

  - `"efs-2026-10-01"`

  - `"google-managed-data-controls-2026-09-01"`

  - `"mcp-client-2026-11-21"`

  - `"platform-efs-attestation-2026-11-05"`

  - `"resumption-2026-10-08"`

  - `"thinking-display-titles-2026-12-01"`

  - `"user-profiles-billing-2026-10-01"`

- `"anthropic-workspace-id": optional string`

  Optional header to select the Workspace for this request. The value is a Workspace ID (for example, `wrkspc_011CZkZaBF1tNoB5wlCeusgy`).

  Only needed for credentials that can act on more than one Workspace. A credential that belongs to a specific Workspace may omit it; if sent, it must match that Workspace.

## Returns

- `data: optional array of BetaManagedAgentsMemoryVersion`

  One page of `memory_version` objects, ordered by `created_at` descending (newest first), with `id` as tiebreak.

  - `type: "memory_version"`

  - `id: string`

    Unique identifier for this version (a `memver_...` value).

  - `created_at: string`

    When this version was written, in RFC 3339 format.

    format: date-time

  - `memory_id: string`

    The ID of the memory that this version belongs to (`mem_...`).

    The ID stays valid after the memory is deleted. Pass it as `memory_id` to [List Memory Versions](https://platform.claude.com/docs/en/api/beta/memory_stores/memory_versions/list?sdk=http) to get the memory's retained versions, including its `deleted` version while the lineage is retained.

  - `memory_store_id: string`

    ID of the memory store this version belongs to (a `memstore_...` value).

  - `operation: BetaManagedAgentsMemoryVersionOperation`

    The kind of mutation this version records: `created`, `modified`, or `deleted`.

    - `"created"`

      The memory was created. The first version in any memory's lineage.

    - `"modified"`

      The memory's `content`, `path`, or both were changed via update. Writes the agent makes through the filesystem mount also appear as `modified`.

    - `"deleted"`

      The memory was deleted. The `content`, `content_size_bytes`, and `content_sha256` fields are `null` on this version. The preceding version, while it is retained, records the deleted content's size and hash.

  - `content: optional string or null`

    The memory's UTF-8 text content as of this version. `null` when `view=basic`, when `operation` is `deleted`, or when `redacted_at` is set.

  - `content_sha256: optional string or null`

    Lowercase hex SHA-256 digest of `content` as of this version (64 characters). `null` when `redacted_at` is set or `operation` is `deleted`. Populated regardless of `view` otherwise.

  - `content_size_bytes: optional number or null`

    Size of `content` in bytes as of this version. `null` when `redacted_at` is set or `operation` is `deleted`. Populated regardless of `view` otherwise.

    format: int32

  - `created_by: optional BetaManagedAgentsActor`

    Who made this change to the memory, or `null` if the author wasn't recorded.

    Redacting the version doesn't change this field. A `session_actor` here is an agent that wrote through the store's mounted filesystem at `/mnt/memory/`. The version doesn't record the API key that created that session. So the author in `created_by` is who made the change, not who is ultimately responsible for it.

    You can [retrieve the session](https://platform.claude.com/docs/en/api/beta/sessions/retrieve?sdk=http) to learn more about where the change came from.

    - `BetaManagedAgentsSessionActor object`

      An agent acting during a session, for example through the session's mounted filesystem. It names the session itself, not the user or API key that started the session.

      - `type: "session_actor"`

      - `session_id: string`

        ID of the session (a `sesn_...` value). Look up the session via [Retrieve a session](https://platform.claude.com/docs/en/api/beta/sessions/retrieve?sdk=http) for further provenance.

        minLength: 1

    - `BetaManagedAgentsAPIActor object`

      A direct caller of the public API, identified by the API key that authenticated the request.

      - `type: "api_actor"`

      - `api_key_id: string`

        ID of the API key (an `apikey_...` value). This identifies the key, not the secret.

        minLength: 1

    - `BetaManagedAgentsUserActor object`

      A human user, for example acting through the Anthropic Console.

      - `type: "user_actor"`

      - `user_id: string`

        ID of the user (a `user_...` value).

        minLength: 1

    - `BetaManagedAgentsServiceAccountActor object`

      A workload authenticated as a service account, for example via Workload Identity Federation.

      - `type: "service_account_actor"`

      - `service_account_id: string`

        ID of the service account (a `svac_...` value).

        minLength: 1

  - `path: optional string or null`

    The memory's path at the time of this write. `null` if and only if `redacted_at` is set.

  - `redacted_at: optional string or null`

    When the version was redacted, in RFC 3339, or `null` if it hasn't been.

    When set, `content`, `path`, `content_size_bytes`, and `content_sha256` are `null`.

    See the [memory guide](https://platform.claude.com/docs/en/managed-agents/memory?sdk=http#redact-a-version) to learn more about redaction.

    format: date-time

  - `redacted_by: optional BetaManagedAgentsActor`

    Who redacted this version, or `null` if it has not been redacted. In practice always an `api_actor`, `user_actor`, or `service_account_actor` (agents do not have a redact capability).

- `next_page: optional string or null`

  The value to pass as `page` to get the next page, or `null` if there are no more results.

## Example

```bash
curl https://api.anthropic.com/v1/memory_stores/$MEMORY_STORE_ID/memory_versions \
    -H 'anthropic-version: 2026-10-21' \
    -H 'anthropic-beta: agent-memory-2026-07-22' \
    -H "Authorization: Bearer $ANTHROPIC_API_KEY"
```

### Response (200)

```json
{
  "data": [
    {
      "id": "memver_011CZkZBJq5dWxk9fVLNcPht",
      "created_at": "2026-03-15T10:00:00Z",
      "memory_id": "mem_011CZkZ9X2dpNyB6YbtxvB6e",
      "memory_store_id": "memstore_01Wf3kQ8tZxB2mVr7HcJ4aNd",
      "operation": "created",
      "type": "memory_version",
      "content": null,
      "content_sha256": "ba7936d94c84d948a2232088f78228f175df6a8353b2d5bc9228eee5794a0024",
      "content_size_bytes": 28,
      "created_by": {
        "session_id": "sesn_011CZkZAtmR3yMPDzynEDxu7",
        "type": "session_actor"
      },
      "path": "/preferences/formatting.md",
      "redacted_at": null,
      "redacted_by": {
        "session_id": "x",
        "type": "session_actor"
      }
    }
  ],
  "next_page": "page_MjAyNS0wNS0xNFQwMDowMDowMFo="
}
```

## Example (Claude Platform on AWS)

```bash
curl https://aws-external-anthropic.$AWS_REGION.api.aws/v1/memory_stores/$MEMORY_STORE_ID/memory_versions \
    -H 'anthropic-version: 2026-10-21' \
    -H 'anthropic-beta: agent-memory-2026-07-22' \
    --aws-sigv4 "aws:amz:$AWS_REGION:aws-external-anthropic" \
    --user "$AWS_ACCESS_KEY_ID:$AWS_SECRET_ACCESS_KEY" \
    -H "x-amz-security-token: $AWS_SESSION_TOKEN" \
    -H "anthropic-workspace-id: $ANTHROPIC_AWS_WORKSPACE_ID"
```

## Example (Google Cloud, Anthropic managed)

```bash
curl https://claude.googleapis.com/v1/projects/$ANTHROPIC_GOOGLE_CLOUD_PROJECT/locations/global/workspaces/$ANTHROPIC_GOOGLE_CLOUD_WORKSPACE_ID/invoke/v1/memory_stores/$MEMORY_STORE_ID/memory_versions \
    -H 'anthropic-version: 2026-10-21' \
    -H 'anthropic-beta: agent-memory-2026-07-22' \
    -H "Authorization: Bearer $(gcloud auth application-default print-access-token)"
```