---
title: List Message Batches
url: https://platform.claude.com/docs/en/api/beta/messages/batches/list
---

# List Message Batches

**GET** `/v1/messages/batches`

List all Message Batches within a Workspace. Most recently created batches are returned first.

Learn more about the Message Batches API in our [user guide](https://platform.claude.com/docs/en/build-with-claude/batch-processing?sdk=http)

## Query parameters

- `after_id: optional string`

  ID of the object to use as a cursor for pagination. When provided, returns the page of results immediately after this object.

- `before_id: optional string`

  ID of the object to use as a cursor for pagination. When provided, returns the page of results immediately before this object.

- `limit: optional number`

  Number of items to return per page.

  Defaults to `20`. Ranges from `1` to `1000`.

  default: 20, minimum: 1, maximum: 1000

## Headers

- `"anthropic-version": optional string`

  The version of the Claude API you want to use.

  Read more about versioning and our version history [here](https://platform.claude.com/docs/en/api/versioning?sdk=http).

- `"anthropic-beta": optional array of AnthropicBeta`

  Optional header to specify the beta version(s) you want to use.

  - `string`

  - `"computer-use-2024-10-22"`

  - `"computer-use-2025-01-24"`

  - `"output-128k-2025-02-19"`

  - `"mcp-client-2025-04-04"`

  - `"mcp-client-2025-11-20"`

  - `"dev-full-thinking-2025-05-14"`

  - `"interleaved-thinking-2025-05-14"`

  - `"code-execution-2025-05-22"`

  - `"context-1m-2025-08-07"`

  - `"context-management-2025-06-27"`

  - `"model-context-window-exceeded-2025-08-26"`

  - `"fast-mode-2026-02-01"`

  - `"output-300k-2026-03-24"`

  - `"user-profiles-2026-03-24"`

  - `"user-profiles-2026-08-18"`

  - `"user-profiles-2026-09-04"`

  - `"advisor-tool-2026-03-01"`

  - `"managed-agents-2026-04-01"`

  - `"dreaming-2026-04-21"`

  - `"thinking-token-count-2026-05-13"`

  - `"server-side-fallback-2026-06-01"`

  - `"server-side-fallback-2026-07-01"`

  - `"fallback-credit-2026-06-01"`

  - `"fallback-credit-2026-07-01"`

  - `"agent-memory-2026-07-22"`

  - `"mid-conversation-tool-changes-2026-07-01"`

  - `"compact-2026-01-12"`

  - `"computer-use-2025-11-24"`

  - `"mcp-tunnels-2026-06-22"`

  - `"structured-outputs-2025-11-13"`

  - `"task-budgets-2026-03-13"`

  - `"thinking-display-updates-2026-08-18"`

  - `"mid-conversation-output-config-2026-07-01"`

  - `"thinking-binding-controls-2026-08-01"`

  - `"mid-conversation-system-clear-at-2026-08-21"`

  - `"compact-2026-09-04"`

  - `"inline-tools-2026-09-15"`

  - `"mcp-client-2026-09-15"`

  - `"ce-plugins-2026-09-01"`

  - `"spend-limit-reads-2026-09-26"`

  - `"telemetry-destinations-2026-08-11"`

  - `"webhooks-2026-10-07"`

  - `"admin-user-sign-out-2026-10-08"`

  - `"message-threads-2026-08-12"`

  - `"analytics-usage-cost-2026-08-24"`

  - `"experimental-claude-tag-2026-10-21"`

  - `"admin-ip-allowlist-2026-10-22"`

  - `"ce-claude-code-managed-settings-2026-10-06"`

  - `"ce-connectors-2026-09-16"`

  - `"ce-project-tags-2026-10-09"`

  - `"efs-2026-10-01"`

  - `"google-managed-data-controls-2026-09-01"`

  - `"mcp-client-2026-11-21"`

  - `"platform-efs-attestation-2026-11-05"`

  - `"resumption-2026-10-08"`

  - `"thinking-display-titles-2026-12-01"`

  - `"user-profiles-billing-2026-10-01"`

- `"anthropic-workspace-id": optional string`

  Optional header to select the Workspace for this request. The value is a Workspace ID (for example, `wrkspc_011CZkZaBF1tNoB5wlCeusgy`).

  Only needed for credentials that can act on more than one Workspace. A credential that belongs to a specific Workspace may omit it; if sent, it must match that Workspace.

## Returns

- `data: array of BetaMessageBatch`

  - `type: "message_batch"`

    Object type.

    For Message Batches, this is always `"message_batch"`.

    default: message_batch

  - `id: string`

    Unique object identifier.

    The format and length of IDs may change over time.

  - `archived_at: string or null`

    RFC 3339 datetime string representing the time at which the Message Batch was archived and its results became unavailable.

    format: date-time

  - `cancel_initiated_at: string or null`

    RFC 3339 datetime string representing the time at which cancellation was initiated for the Message Batch. Specified only if cancellation was initiated.

    format: date-time

  - `created_at: string`

    RFC 3339 datetime string representing the time at which the Message Batch was created.

    format: date-time

  - `ended_at: string or null`

    RFC 3339 datetime string representing the time at which processing for the Message Batch ended. Specified only once processing ends.

    Processing ends when every request in a Message Batch has either succeeded, errored, canceled, or expired.

    format: date-time

  - `expires_at: string`

    RFC 3339 datetime string representing the time at which the Message Batch will expire and end processing, which is 24 hours after creation.

    format: date-time

  - `processing_status: "in_progress" or "canceling" or "ended"`

    Processing status of the Message Batch.

    - `"in_progress"`

    - `"canceling"`

    - `"ended"`

  - `request_counts: BetaMessageBatchRequestCounts`

    Tallies requests within the Message Batch, categorized by their status.

    Requests start as `processing` and move to one of the other statuses only once processing of the entire batch ends. The sum of all values always matches the total number of requests in the batch.

    - `canceled: number`

      Number of requests in the Message Batch that have been canceled.

      This is zero until processing of the entire Message Batch has ended.

      default: 0

    - `errored: number`

      Number of requests in the Message Batch that encountered an error.

      This is zero until processing of the entire Message Batch has ended.

      default: 0

    - `expired: number`

      Number of requests in the Message Batch that have expired.

      This is zero until processing of the entire Message Batch has ended.

      default: 0

    - `processing: number`

      Number of requests in the Message Batch that are processing.

      default: 0

    - `succeeded: number`

      Number of requests in the Message Batch that have completed successfully.

      This is zero until processing of the entire Message Batch has ended.

      default: 0

  - `results_url: string or null`

    URL to a `.jsonl` file containing the results of the Message Batch requests. Specified only once processing ends.

    Results in the file are not guaranteed to be in the same order as requests. Use the `custom_id` field to match results to requests.

- `first_id: string or null`

  First ID in the `data` list. Can be used as the `before_id` for the previous page.

- `has_more: boolean`

  Indicates if there are more results in the requested page direction.

- `last_id: string or null`

  Last ID in the `data` list. Can be used as the `after_id` for the next page.

## Errors

Any method can also return the general [HTTP errors](https://platform.claude.com/docs/en/api/errors?sdk=http).

Each code below is the value of `error.details.error_code` in the response body.

- `claude_code_key_creator_not_member` (HTTP status 400)

  The API key belongs to the Claude Code workspace, and the user who created it is no longer a member of the organization or of that workspace.

- `organization_on_hold` (HTTP status 400)

  Anthropic has disabled the organization for trust and safety reasons. An organization disabled for any other reason, such as billing, does not get this code. `appeal_url`, when present, is where the organization can appeal.

## Example

```bash
curl https://api.anthropic.com/v1/messages/batches \
    -H 'anthropic-version: 2026-10-21' \
    -H "Authorization: Bearer $ANTHROPIC_API_KEY"
```

### Response (200)

```json
{
  "data": [
    {
      "id": "msgbatch_013Zva2CMHLNnXjNJJKqJ2EF",
      "archived_at": "2024-08-20T18:37:24.100435Z",
      "cancel_initiated_at": "2024-08-20T18:37:24.100435Z",
      "created_at": "2024-08-20T18:37:24.100435Z",
      "ended_at": "2024-08-20T18:37:24.100435Z",
      "expires_at": "2024-08-20T18:37:24.100435Z",
      "processing_status": "in_progress",
      "request_counts": {
        "canceled": 10,
        "errored": 30,
        "expired": 10,
        "processing": 100,
        "succeeded": 50
      },
      "results_url": "https://api.anthropic.com/v1/messages/batches/msgbatch_013Zva2CMHLNnXjNJJKqJ2EF/results",
      "type": "message_batch"
    }
  ],
  "first_id": "first_id",
  "has_more": true,
  "last_id": "last_id"
}
```

## Example (Claude Platform on AWS)

```bash
curl https://aws-external-anthropic.$AWS_REGION.api.aws/v1/messages/batches \
    -H 'anthropic-version: 2026-10-21' \
    --aws-sigv4 "aws:amz:$AWS_REGION:aws-external-anthropic" \
    --user "$AWS_ACCESS_KEY_ID:$AWS_SECRET_ACCESS_KEY" \
    -H "x-amz-security-token: $AWS_SESSION_TOKEN" \
    -H "anthropic-workspace-id: $ANTHROPIC_AWS_WORKSPACE_ID"
```

## Example (Google Cloud, Anthropic managed)

```bash
curl https://claude.googleapis.com/v1/projects/$ANTHROPIC_GOOGLE_CLOUD_PROJECT/locations/global/workspaces/$ANTHROPIC_GOOGLE_CLOUD_WORKSPACE_ID/invoke/v1/messages/batches \
    -H 'anthropic-version: 2026-10-21' \
    -H "Authorization: Bearer $(gcloud auth application-default print-access-token)"
```