---
title: List Models
url: https://platform.claude.com/docs/en/api/beta/models/list
---

# List Models

**GET** `/v1/models`

List available models.

The Models API response can be used to determine which models are available for use in the API. More recently released models are listed first.

## Query parameters

- `after_id: optional string`

  ID of the object to use as a cursor for pagination. When provided, returns the page of results immediately after this object.

- `before_id: optional string`

  ID of the object to use as a cursor for pagination. When provided, returns the page of results immediately before this object.

- `"lifecycle[]": optional array of "active" or "deprecated" or "retired"`

  Filter the list to models in any of the given lifecycle stages (`active`, `deprecated`, or `retired`). Up to 3 values. When omitted, the list contains the `active` and `deprecated` models; `retired` models appear only when `retired` is requested explicitly.

  maxItems: 3

  - `"active"`

  - `"deprecated"`

  - `"retired"`

- `limit: optional number`

  Number of items to return per page.

  Defaults to `20`. Ranges from `1` to `1000`.

  default: 20, minimum: 1, maximum: 1000

## Headers

- `"anthropic-version": optional string`

  The version of the Claude API you want to use.

  Read more about versioning and our version history [here](https://platform.claude.com/docs/en/api/versioning?sdk=http).

- `"anthropic-beta": optional array of AnthropicBeta`

  Optional header to specify the beta version(s) you want to use.

  - `string`

  - `"computer-use-2024-10-22"`

  - `"computer-use-2025-01-24"`

  - `"output-128k-2025-02-19"`

  - `"mcp-client-2025-04-04"`

  - `"mcp-client-2025-11-20"`

  - `"dev-full-thinking-2025-05-14"`

  - `"interleaved-thinking-2025-05-14"`

  - `"code-execution-2025-05-22"`

  - `"context-1m-2025-08-07"`

  - `"context-management-2025-06-27"`

  - `"model-context-window-exceeded-2025-08-26"`

  - `"fast-mode-2026-02-01"`

  - `"output-300k-2026-03-24"`

  - `"user-profiles-2026-03-24"`

  - `"user-profiles-2026-08-18"`

  - `"user-profiles-2026-09-04"`

  - `"advisor-tool-2026-03-01"`

  - `"managed-agents-2026-04-01"`

  - `"dreaming-2026-04-21"`

  - `"thinking-token-count-2026-05-13"`

  - `"server-side-fallback-2026-06-01"`

  - `"server-side-fallback-2026-07-01"`

  - `"fallback-credit-2026-06-01"`

  - `"fallback-credit-2026-07-01"`

  - `"agent-memory-2026-07-22"`

  - `"mid-conversation-tool-changes-2026-07-01"`

  - `"compact-2026-01-12"`

  - `"computer-use-2025-11-24"`

  - `"mcp-tunnels-2026-06-22"`

  - `"structured-outputs-2025-11-13"`

  - `"task-budgets-2026-03-13"`

  - `"thinking-display-updates-2026-08-18"`

  - `"mid-conversation-output-config-2026-07-01"`

  - `"thinking-binding-controls-2026-08-01"`

  - `"mid-conversation-system-clear-at-2026-08-21"`

  - `"compact-2026-09-04"`

  - `"inline-tools-2026-09-15"`

  - `"mcp-client-2026-09-15"`

  - `"ce-plugins-2026-09-01"`

  - `"spend-limit-reads-2026-09-26"`

  - `"telemetry-destinations-2026-08-11"`

  - `"webhooks-2026-10-07"`

  - `"admin-user-sign-out-2026-10-08"`

  - `"message-threads-2026-08-12"`

  - `"analytics-usage-cost-2026-08-24"`

  - `"experimental-claude-tag-2026-10-21"`

  - `"admin-ip-allowlist-2026-10-22"`

  - `"ce-claude-code-managed-settings-2026-10-06"`

  - `"ce-connectors-2026-09-16"`

  - `"ce-project-tags-2026-10-09"`

  - `"efs-2026-10-01"`

  - `"google-managed-data-controls-2026-09-01"`

  - `"mcp-client-2026-11-21"`

  - `"platform-efs-attestation-2026-11-05"`

  - `"resumption-2026-10-08"`

  - `"thinking-display-titles-2026-12-01"`

  - `"user-profiles-billing-2026-10-01"`

- `"anthropic-workspace-id": optional string`

  Optional header to select the Workspace for this request. The value is a Workspace ID (for example, `wrkspc_011CZkZaBF1tNoB5wlCeusgy`).

  Only needed for credentials that can act on more than one Workspace. A credential that belongs to a specific Workspace may omit it; if sent, it must match that Workspace.

## Returns

- `data: array of BetaModelInfo`

  - `type: "model"`

    Object type.

    For Models, this is always `"model"`.

    default: model

  - `id: string`

    Unique model identifier.

  - `allowed_fallback_models: array of string or null`

    Model IDs this model accepts as `fallbacks[i].model` on the Messages API. An empty list means the `fallbacks` parameter is not supported for this model as primary.

  - `capabilities: BetaModelCapabilities or null`

    Object mapping capability names to their support details. Keys are always present for all known capabilities.

    - `async_tools: BetaCapabilitySupport`

      Whether the model accepts async tools: the `wait_20261101` tool, a `tool_result` whose `status` is `running`, and later results for the same tool call. When `supported` is false, a request that uses any of them gets a 400 from this model.

      - `supported: boolean`

        Whether this capability is supported by the model.

    - `batch: BetaCapabilitySupport`

      Whether the model supports the Batch API.

    - `citations: BetaCapabilitySupport`

      Whether the model supports citation generation.

    - `code_execution: BetaCapabilitySupport`

      Whether code that the model runs in the code execution tool can call the request's other tools, as in programmatic tool calling and dynamic filtering for web search and web fetch. Support for the code execution tool itself is in `server_tools.code_execution`.

    - `compaction: BetaCompactionCapability or null`

      Server-side compaction support (the top-level `compaction` parameter) and the accepted `compaction.type` values.

      - `summarize: BetaCapabilitySupport`

        Whether the summarize compaction type is supported.

      - `supported: boolean`

        Whether this capability is supported by the model.

    - `context_management: BetaContextManagementCapability`

      Context management support and available strategies.

      - `clear_thinking_20251015: BetaCapabilitySupport or null`

        Whether the clear_thinking_20251015 strategy is supported.

      - `clear_tool_uses_20250919: BetaCapabilitySupport or null`

        Whether the clear_tool_uses_20250919 strategy is supported.

      - `compact_20260112: BetaCapabilitySupport or null`

        Whether the compact_20260112 strategy is supported.

      - `supported: boolean`

        Whether this capability is supported by the model.

    - `effort: BetaEffortCapability`

      Effort (reasoning_effort) support and available levels.

      - `high: BetaCapabilitySupport`

        Whether the model supports high effort level.

      - `low: BetaCapabilitySupport`

        Whether the model supports low effort level.

      - `max: BetaCapabilitySupport`

        Whether the model supports max effort level.

      - `medium: BetaCapabilitySupport`

        Whether the model supports medium effort level.

      - `supported: boolean`

        Whether this capability is supported by the model.

      - `xhigh: BetaCapabilitySupport or null`

        Whether the model supports xhigh effort level.

    - `image_input: BetaCapabilitySupport`

      Whether the model accepts image content blocks.

    - `pdf_input: BetaCapabilitySupport`

      Whether the model accepts PDF content blocks.

    - `server_tools: BetaServerToolsCapability`

      Whether this model supports the web search and code execution server tools. `supported` is true when the model supports at least one of the tools. A supported tool can still be rejected for your organization, for example when an admin has turned web search off.

      - `code_execution: BetaCapabilitySupport`

        Whether the model supports the code execution tool: true when the model supports at least one version of the tool, not necessarily every version.

      - `supported: boolean`

        Whether this capability is supported by the model.

      - `web_search: BetaCapabilitySupport`

        Whether the model supports the web search tool: true when the model supports at least one version of the tool, not necessarily every version.

    - `structured_outputs: BetaCapabilitySupport`

      Whether the model supports structured output / JSON mode / strict tool schemas.

    - `thinking: BetaThinkingCapability`

      Thinking capability and supported type configurations.

      - `supported: boolean`

        Whether this capability is supported by the model.

      - `types: BetaThinkingTypes`

        Supported thinking type configurations.

        - `adaptive: BetaCapabilitySupport`

          Whether the model accepts thinking with type 'adaptive' (the model decides whether and how much to think).

        - `between_tools: BetaCapabilitySupport`

          Whether the model accepts thinking with type 'between_tools' (thinking turned off, and any short progress updates the model writes between tool calls come back as thinking blocks). False exactly when a request that sends it gets a 400 from this model. A request that sends 'between_tools' can still be rejected for another reason, such as an effort level the model does not allow with thinking off.

        - `disabled: BetaCapabilitySupport`

          Whether the model accepts thinking with type 'disabled' (thinking turned off). False exactly when a request that sends it gets a 400 from this model. True on a model that does not support thinking. A request that sends 'disabled' can still be rejected for another reason, such as an effort level the model does not allow with thinking off.

        - `enabled: BetaCapabilitySupport`

          Whether the model accepts thinking with type 'enabled' (extended thinking with a caller-set `budget_tokens`).

  - `created_at: string`

    RFC 3339 datetime string representing the time at which the model was released. May be set to an epoch value if the release date is unknown.

    format: date-time

  - `deprecated_at: string or null`

    RFC 3339 datetime string representing the time of the model's most recent deprecation. Populated for `deprecated` and `retired` models; `null` while the model is `active`.

    format: date-time

  - `display_name: string`

    A human-readable name for the model.

  - `lifecycle: "active" or "deprecated" or "retired"`

    The model's current lifecycle stage.

    - `active`: The model is available for use, open to new adopters, and not scheduled for retirement.
    - `deprecated`: The model remains callable for organizations with existing access, but is headed for retirement and closed to new adopters.
    - `retired`: The model is no longer available for use; inference requests naming it fail. It remains in the catalogue as the historical record of its retirement.

    default: active

    - `"active"`

    - `"deprecated"`

    - `"retired"`

  - `line: BetaModelLine or null`

    The model line this model belongs to, such as `opus` for both Claude Opus 4.5 and Claude Opus 4.6. More lines may be added. `null` when the model belongs to no line; do not infer a line from the `id`.

    - `"haiku"`

    - `"sonnet"`

    - `"opus"`

    - `"fable"`

    - `"mythos"`

  - `max_input_tokens: number or null`

    Maximum input context window size in tokens for this model.

  - `max_tokens: number or null`

    Maximum value for the `max_tokens` parameter when using this model.

  - `retires_at: string or null`

    RFC 3339 datetime string representing the model's currently scheduled retirement date. The schedule can be revised until retirement occurs; `null` while the model is `active` or while no retirement is scheduled. A past date on a `deprecated` model means retirement is overdue, not that it has occurred: `lifecycle` is the retirement signal.

    format: date-time

- `first_id: string or null`

  First ID in the `data` list. Can be used as the `before_id` for the previous page.

- `has_more: boolean`

  Indicates if there are more results in the requested page direction.

- `last_id: string or null`

  Last ID in the `data` list. Can be used as the `after_id` for the next page.

## Errors

Any method can also return the general [HTTP errors](https://platform.claude.com/docs/en/api/errors?sdk=http).

Each code below is the value of `error.details.error_code` in the response body.

- `claude_code_key_creator_not_member` (HTTP status 400)

  The API key belongs to the Claude Code workspace, and the user who created it is no longer a member of the organization or of that workspace.

- `organization_on_hold` (HTTP status 400)

  Anthropic has disabled the organization for trust and safety reasons. An organization disabled for any other reason, such as billing, does not get this code. `appeal_url`, when present, is where the organization can appeal.

## Example

```bash
curl https://api.anthropic.com/v1/models \
    -H 'anthropic-version: 2026-10-21' \
    -H "Authorization: Bearer $ANTHROPIC_API_KEY"
```

### Response (200)

```json
{
  "data": [
    {
      "id": "claude-opus-5-5",
      "allowed_fallback_models": [
        "string"
      ],
      "capabilities": {
        "async_tools": {
          "supported": true
        },
        "batch": {
          "supported": true
        },
        "citations": {
          "supported": true
        },
        "code_execution": {
          "supported": true
        },
        "compaction": {
          "summarize": {
            "supported": true
          },
          "supported": true
        },
        "context_management": {
          "clear_thinking_20251015": {
            "supported": true
          },
          "clear_tool_uses_20250919": {
            "supported": true
          },
          "compact_20260112": {
            "supported": true
          },
          "supported": true
        },
        "effort": {
          "high": {
            "supported": true
          },
          "low": {
            "supported": true
          },
          "max": {
            "supported": true
          },
          "medium": {
            "supported": true
          },
          "supported": true,
          "xhigh": {
            "supported": true
          }
        },
        "image_input": {
          "supported": true
        },
        "pdf_input": {
          "supported": true
        },
        "server_tools": {
          "code_execution": {
            "supported": true
          },
          "supported": true,
          "web_search": {
            "supported": true
          }
        },
        "structured_outputs": {
          "supported": true
        },
        "thinking": {
          "supported": true,
          "types": {
            "adaptive": {
              "supported": true
            },
            "between_tools": {
              "supported": true
            },
            "disabled": {
              "supported": true
            },
            "enabled": {
              "supported": true
            }
          }
        }
      },
      "created_at": "2026-09-21T00:00:00Z",
      "deprecated_at": "2019-12-27T18:11:19.117Z",
      "display_name": "Claude Opus 5.5",
      "lifecycle": "active",
      "line": "opus",
      "max_input_tokens": 0,
      "max_tokens": 0,
      "retires_at": "2019-12-27T18:11:19.117Z",
      "type": "model"
    }
  ],
  "first_id": "first_id",
  "has_more": true,
  "last_id": "last_id"
}
```

## Example (Claude Platform on AWS)

```bash
curl https://aws-external-anthropic.$AWS_REGION.api.aws/v1/models \
    -H 'anthropic-version: 2026-10-21' \
    --aws-sigv4 "aws:amz:$AWS_REGION:aws-external-anthropic" \
    --user "$AWS_ACCESS_KEY_ID:$AWS_SECRET_ACCESS_KEY" \
    -H "x-amz-security-token: $AWS_SESSION_TOKEN" \
    -H "anthropic-workspace-id: $ANTHROPIC_AWS_WORKSPACE_ID"
```

## Example (Google Cloud, Anthropic managed)

```bash
curl https://claude.googleapis.com/v1/projects/$ANTHROPIC_GOOGLE_CLOUD_PROJECT/locations/global/workspaces/$ANTHROPIC_GOOGLE_CLOUD_WORKSPACE_ID/invoke/v1/models \
    -H 'anthropic-version: 2026-10-21' \
    -H "Authorization: Bearer $(gcloud auth application-default print-access-token)"
```