---
title: List Organization Rate Limits
url: https://platform.claude.com/docs/en/api/beta/organization/rate_limits/list
---

# List Organization Rate Limits

**GET** `/v1/organizations/rate_limits`

List Messages API rate limits for your organization.

Each entry corresponds to one rate-limit group (either a model family
or an API-surface category such as the Message Batches API or the web
search tool) and contains the set of limiter values that apply to it.

When `limit` is omitted, every matching entry is returned in a single
page; when `limit` truncates the result, follow `next_page` to fetch
the remaining entries.

## Query parameters

- `group_type: optional "batch" or "files" or "model_group" or 3 more`

  Filter by group type.

  - `"batch"`

  - `"files"`

  - `"model_group"`

  - `"skills"`

  - `"token_count"`

  - `"web_search"`

- `limit: optional number`

  Maximum number of items to return per page. Ranges from `1` to `1000`.

  When omitted, every remaining entry is returned in a single page and `next_page` is `null`.

  minimum: 1, maximum: 1000

- `model: optional string`

  Filter to the single entry containing this model. Accepts full model names and aliases. Returns 404 if the model is not found or has no rate limits for this organization.

- `page: optional string`

  Opaque cursor from a previous response's `next_page`.

## Headers

- `"anthropic-version": optional string`

  The version of the Claude API you want to use.

  Read more about versioning and our version history [here](https://platform.claude.com/docs/en/api/versioning?sdk=http).

## Returns

- `data: array of BetaOrganizationRateLimit`

  Rate-limit entries for the organization, one per group.

  - `type: "rate_limit"`

    Object type. Always `rate_limit` for organization rate-limit entries.

    default: rate_limit

  - `id: string`

    Identifier of this rate-limit entry. It is stable within the organization and differs between organizations; the group's own identifier is `group.id`. Pass it as `rate_limit_id` to set a workspace's overrides for this group.

  - `group: BetaOrganizationRateLimitModelGroup or BetaOrganizationRateLimitBatchGroup or BetaOrganizationRateLimitTokenCountGroup or 3 more`

    The rate-limit group this entry's limits apply to.

    - `BetaOrganizationRateLimitModelGroup object`

      - `type: "model_group"`

        Always `model_group`: a family of models.

        default: model_group

      - `id: string`

        Opaque identifier of the rate-limit group (for example, `rlg_01VPTCmyiu5ZLsWkcxYG2pY8`). It is the same in every organization and never changes, unlike the entry's own identifier, which differs per organization.

      - `display_name: string`

        Human-readable name of the model group (for example, `Claude Sonnet 4.x`). For display only; it may change.

    - `BetaOrganizationRateLimitBatchGroup object`

      - `type: "batch"`

        Always `batch`: the Message Batches API.

        default: batch

      - `id: string`

        Opaque identifier of the rate-limit group (for example, `rlg_01VPTCmyiu5ZLsWkcxYG2pY8`). It is the same in every organization and never changes, unlike the entry's own identifier, which differs per organization.

    - `BetaOrganizationRateLimitTokenCountGroup object`

      - `type: "token_count"`

        Always `token_count`: the Token Count API.

        default: token_count

      - `id: string`

        Opaque identifier of the rate-limit group (for example, `rlg_01VPTCmyiu5ZLsWkcxYG2pY8`). It is the same in every organization and never changes, unlike the entry's own identifier, which differs per organization.

    - `BetaOrganizationRateLimitFilesGroup object`

      - `type: "files"`

        Always `files`: the Files API.

        default: files

      - `id: string`

        Opaque identifier of the rate-limit group (for example, `rlg_01VPTCmyiu5ZLsWkcxYG2pY8`). It is the same in every organization and never changes, unlike the entry's own identifier, which differs per organization.

    - `BetaOrganizationRateLimitSkillsGroup object`

      - `type: "skills"`

        Always `skills`: the Skills API.

        default: skills

      - `id: string`

        Opaque identifier of the rate-limit group (for example, `rlg_01VPTCmyiu5ZLsWkcxYG2pY8`). It is the same in every organization and never changes, unlike the entry's own identifier, which differs per organization.

    - `BetaOrganizationRateLimitWebSearchGroup object`

      - `type: "web_search"`

        Always `web_search`: the Messages API web search tool.

        default: web_search

      - `id: string`

        Opaque identifier of the rate-limit group (for example, `rlg_01VPTCmyiu5ZLsWkcxYG2pY8`). It is the same in every organization and never changes, unlike the entry's own identifier, which differs per organization.

  - `limits: array of BetaOrganizationRateLimitValue`

    The limiter values that apply to this group.

    - `type: string`

      The limiter type (for example, `requests_per_minute` or `input_tokens_per_minute_cache_aware`).

    - `value: number`

      The configured limit value for this limiter type.

  - `models: array of string or null`

    Model names this entry's limits apply to, including aliases. `null` when `group.type` is not `"model_group"`. The list covers the models your organization has access to, so it can differ between organizations.

- `next_page: string or null`

  Opaque cursor for the next page of results, or `null` when no entries remain beyond this response.

## Example

```bash
curl https://api.anthropic.com/v1/organizations/rate_limits \
    -H 'anthropic-version: 2026-10-21' \
    -H "Authorization: Bearer $ANTHROPIC_API_KEY"
```

### Response (200)

```json
{
  "data": [
    {
      "id": "id",
      "group": {
        "id": "id",
        "display_name": "display_name",
        "type": "model_group"
      },
      "limits": [
        {
          "type": "type",
          "value": 0
        }
      ],
      "models": [
        "string"
      ],
      "type": "rate_limit"
    }
  ],
  "next_page": "next_page"
}
```

## Example (Claude Platform on AWS)

```bash
curl https://aws-external-anthropic.$AWS_REGION.api.aws/v1/organizations/rate_limits \
    -H 'anthropic-version: 2026-10-21' \
    --aws-sigv4 "aws:amz:$AWS_REGION:aws-external-anthropic" \
    --user "$AWS_ACCESS_KEY_ID:$AWS_SECRET_ACCESS_KEY" \
    -H "x-amz-security-token: $AWS_SESSION_TOKEN" \
    -H "anthropic-workspace-id: $ANTHROPIC_AWS_WORKSPACE_ID"
```

## Example (Google Cloud, Anthropic managed)

```bash
curl https://claude.googleapis.com/v1/projects/$ANTHROPIC_GOOGLE_CLOUD_PROJECT/locations/global/claudeOrganization/invoke/v1/organizations/rate_limits \
    -H 'anthropic-version: 2026-10-21' \
    -H "Authorization: Bearer $(gcloud auth application-default print-access-token)"
```