---
title: List Organization Webhook Endpoints
url: https://platform.claude.com/docs/en/api/beta/organization/webhooks/list
---

# List Organization Webhook Endpoints

**GET** `/v1/organizations/webhooks`

List the organization's webhook endpoints.

An organization webhook endpoint belongs to the organization rather than to one of its workspaces. The list does not include webhook endpoints that
belong to a workspace.

Every request must include the beta header `anthropic-beta: webhooks-2026-10-07`. A request without it returns `404`, exactly as if this API did not exist. Anthropic turns organization webhook endpoints on for each organization; until yours is on, requests also return `404`. Organization webhook endpoints are in beta and are not available to organizations with HIPAA readiness enabled.

## Query parameters

- `after_id: optional string`

  ID of the object to use as a cursor for pagination. When provided, returns the page of results immediately after this object.

- `before_id: optional string`

  ID of a webhook endpoint to use as a cursor. Returns the first `limit` endpoints that come before it in list order, not the `limit` endpoints just before it.

- `limit: optional number`

  Number of items to return per page, up to `100`. The default, `0`, means `20`.

  default: 0, minimum: 0, maximum: 100

- `order: optional "asc" or "desc"`

  Sort order by `created_at`. Defaults to `desc`, newest first.

  - `"asc"`

  - `"desc"`

## Headers

- `"anthropic-version": optional string`

  The version of the Claude API you want to use.

  Read more about versioning and our version history [here](https://platform.claude.com/docs/en/api/versioning?sdk=http).

- `"anthropic-beta": array of AnthropicBeta`

  This endpoint is in beta: requests must send `webhooks-2026-10-07` in this header.

  - `string`

  - `"computer-use-2024-10-22"`

  - `"computer-use-2025-01-24"`

  - `"output-128k-2025-02-19"`

  - `"mcp-client-2025-04-04"`

  - `"mcp-client-2025-11-20"`

  - `"dev-full-thinking-2025-05-14"`

  - `"interleaved-thinking-2025-05-14"`

  - `"code-execution-2025-05-22"`

  - `"context-1m-2025-08-07"`

  - `"context-management-2025-06-27"`

  - `"model-context-window-exceeded-2025-08-26"`

  - `"fast-mode-2026-02-01"`

  - `"output-300k-2026-03-24"`

  - `"user-profiles-2026-03-24"`

  - `"user-profiles-2026-08-18"`

  - `"user-profiles-2026-09-04"`

  - `"advisor-tool-2026-03-01"`

  - `"managed-agents-2026-04-01"`

  - `"dreaming-2026-04-21"`

  - `"thinking-token-count-2026-05-13"`

  - `"server-side-fallback-2026-06-01"`

  - `"server-side-fallback-2026-07-01"`

  - `"fallback-credit-2026-06-01"`

  - `"fallback-credit-2026-07-01"`

  - `"agent-memory-2026-07-22"`

  - `"mid-conversation-tool-changes-2026-07-01"`

  - `"compact-2026-01-12"`

  - `"computer-use-2025-11-24"`

  - `"mcp-tunnels-2026-06-22"`

  - `"structured-outputs-2025-11-13"`

  - `"task-budgets-2026-03-13"`

  - `"thinking-display-updates-2026-08-18"`

  - `"mid-conversation-output-config-2026-07-01"`

  - `"thinking-binding-controls-2026-08-01"`

  - `"mid-conversation-system-clear-at-2026-08-21"`

  - `"compact-2026-09-04"`

  - `"inline-tools-2026-09-15"`

  - `"mcp-client-2026-09-15"`

  - `"ce-plugins-2026-09-01"`

  - `"spend-limit-reads-2026-09-26"`

  - `"telemetry-destinations-2026-08-11"`

  - `"webhooks-2026-10-07"`

  - `"admin-user-sign-out-2026-10-08"`

  - `"message-threads-2026-08-12"`

  - `"analytics-usage-cost-2026-08-24"`

  - `"experimental-claude-tag-2026-10-21"`

  - `"admin-ip-allowlist-2026-10-22"`

  - `"ce-claude-code-managed-settings-2026-10-06"`

  - `"ce-connectors-2026-09-16"`

  - `"ce-project-tags-2026-10-09"`

  - `"efs-2026-10-01"`

  - `"google-managed-data-controls-2026-09-01"`

  - `"mcp-client-2026-11-21"`

  - `"platform-efs-attestation-2026-11-05"`

  - `"resumption-2026-10-08"`

  - `"thinking-display-titles-2026-12-01"`

  - `"user-profiles-billing-2026-10-01"`

## Returns

- `data: array of BetaOrganizationWebhookEndpoint`

  The organization webhook endpoints on this page.

  - `id: string`

    ID of the webhook endpoint.

  - `created_at: string`

    When the endpoint was created, in RFC 3339 format.

    format: date-time

  - `description: string`

    Notes about the endpoint. An empty string when none were given.

  - `disabled_reason: string`

    Why Anthropic disabled the endpoint automatically. An empty string when the endpoint is enabled, or when you disabled it.

  - `enabled_events: array of "external_key.failed" or "external_key.recovered" or "external_storage.failed" or 4 more`

    The event types delivered to the endpoint.

    - `"external_key.failed"`

    - `"external_key.recovered"`

    - `"external_storage.failed"`

    - `"external_storage.recovered"`

    - `"user_profile.enforcement_action_opened"`

    - `"user_profile.enforcement_action_resolved"`

    - `"user_profile.program_status_updated"`

  - `name: string`

    A short label for the endpoint. An empty string when none was given.

  - `state: BetaOrganizationWebhookEndpointState`

    Whether deliveries are sent to the endpoint.

    - `"disabled"`

    - `"enabled"`

  - `updated_at: string`

    When the endpoint was last changed, in RFC 3339 format.

    format: date-time

  - `url: string`

    The HTTPS URL that deliveries are sent to.

- `has_more: boolean`

  Whether more endpoints follow this page in list order. With `before_id`, only endpoints before the cursor count.

- `first_id: optional string or null`

  First ID in the `data` list.

- `last_id: optional string or null`

  Last ID in the `data` list. Can be used as the `after_id` for the next page.

## Example

```bash
curl https://api.anthropic.com/v1/organizations/webhooks \
    -H 'anthropic-version: 2026-10-21' \
    -H 'anthropic-beta: webhooks-2026-10-07' \
    -H "Authorization: Bearer $ANTHROPIC_API_KEY"
```

### Response (200)

```json
{
  "data": [
    {
      "id": "id",
      "created_at": "2019-12-27T18:11:19.117Z",
      "description": "description",
      "disabled_reason": "disabled_reason",
      "enabled_events": [
        "external_key.failed"
      ],
      "name": "name",
      "state": "disabled",
      "updated_at": "2019-12-27T18:11:19.117Z",
      "url": "url"
    }
  ],
  "has_more": true,
  "first_id": "first_id",
  "last_id": "last_id"
}
```