---
title: List Plugin Installation Settings
url: https://platform.claude.com/docs/en/api/beta/organization/plugins/installation_settings/list
---

# List Plugin Installation Settings

**GET** `/v1/organizations/plugins/{plugin_id}/installation_settings`

List an organization-owned Plugin's installation settings, which say which
members it is for, most recently created first.

The list holds the Plugin's own organization-wide setting (absent while the Plugin
inherits its marketplace's default) and each RBAC Group's own setting. A
member-owned Plugin has shares instead, so this path returns 404 for one.

**Accepted credentials:** an Admin API key with the `read:plugins` or `read:org_audit` scope, or a Compliance Access Key with the `read:compliance_org_data` scope. That scope is accepted only while the Compliance API is enabled.

**Rate limit:** 300 requests per minute for the organization the key was created in (the parent organization, if the key has no organization of its own), shared by all Plugins API `GET` and validation requests.

The `anthropic-beta: ce-plugins-2026-09-01` header is accepted but not required. A request without it must send `anthropic-version`. The Plugins API is available to Claude Enterprise organizations only. It is not available to Claude Platform (Claude Console) organizations, or to organizations with HIPAA readiness enabled.

## Path parameters

- `plugin_id: string`

  ID of the Plugin (prefixed `plugin_`).

## Query parameters

- `limit: optional number`

  Number of items to return per page.

  Defaults to `20`. Ranges from `1` to `100`.

  default: 20, minimum: 1, maximum: 100

- `organization_id: optional string`

  For a `read:org_audit` or `read:compliance_org_data` key created for all of a parent organization's linked organizations: a child organization of that parent to read instead of the organization the key was created in, given as the organization's UUID or its `org_`-prefixed ID. A value that is neither returns a 400; an organization that is not a child of the key's parent, or where the Plugins API is not available, returns a 404. Any other key may pass only its own organization's ID here; another organization returns a 404. A key with no organization of its own must always pass `organization_id`.

- `page: optional string`

  Optionally set to the `next_page` token from the previous response.

  maxLength: 2048

- `target_type: optional "organization" or "rbac_group"`

  Only settings for this kind of target: `organization` (the organization-wide setting) or `rbac_group` (an RBAC Group's).

  - `"organization"`

  - `"rbac_group"`

## Headers

- `"anthropic-version": optional string`

  The version of the Claude API you want to use.

  Read more about versioning and our version history [here](https://platform.claude.com/docs/en/api/versioning?sdk=http).

- `"anthropic-beta": optional array of AnthropicBeta`

  Optional header to specify the beta version(s) you want to use.

  - `string`

  - `"computer-use-2024-10-22"`

  - `"computer-use-2025-01-24"`

  - `"output-128k-2025-02-19"`

  - `"mcp-client-2025-04-04"`

  - `"mcp-client-2025-11-20"`

  - `"dev-full-thinking-2025-05-14"`

  - `"interleaved-thinking-2025-05-14"`

  - `"code-execution-2025-05-22"`

  - `"context-1m-2025-08-07"`

  - `"context-management-2025-06-27"`

  - `"model-context-window-exceeded-2025-08-26"`

  - `"fast-mode-2026-02-01"`

  - `"output-300k-2026-03-24"`

  - `"user-profiles-2026-03-24"`

  - `"user-profiles-2026-08-18"`

  - `"user-profiles-2026-09-04"`

  - `"advisor-tool-2026-03-01"`

  - `"managed-agents-2026-04-01"`

  - `"dreaming-2026-04-21"`

  - `"thinking-token-count-2026-05-13"`

  - `"server-side-fallback-2026-06-01"`

  - `"server-side-fallback-2026-07-01"`

  - `"fallback-credit-2026-06-01"`

  - `"fallback-credit-2026-07-01"`

  - `"agent-memory-2026-07-22"`

  - `"mid-conversation-tool-changes-2026-07-01"`

  - `"compact-2026-01-12"`

  - `"computer-use-2025-11-24"`

  - `"mcp-tunnels-2026-06-22"`

  - `"structured-outputs-2025-11-13"`

  - `"task-budgets-2026-03-13"`

  - `"thinking-display-updates-2026-08-18"`

  - `"mid-conversation-output-config-2026-07-01"`

  - `"thinking-binding-controls-2026-08-01"`

  - `"mid-conversation-system-clear-at-2026-08-21"`

  - `"compact-2026-09-04"`

  - `"inline-tools-2026-09-15"`

  - `"mcp-client-2026-09-15"`

  - `"ce-plugins-2026-09-01"`

  - `"spend-limit-reads-2026-09-26"`

  - `"telemetry-destinations-2026-08-11"`

  - `"webhooks-2026-10-07"`

  - `"admin-user-sign-out-2026-10-08"`

  - `"message-threads-2026-08-12"`

  - `"analytics-usage-cost-2026-08-24"`

  - `"experimental-claude-tag-2026-10-21"`

  - `"admin-ip-allowlist-2026-10-22"`

  - `"ce-claude-code-managed-settings-2026-10-06"`

  - `"ce-connectors-2026-09-16"`

  - `"ce-project-tags-2026-10-09"`

  - `"efs-2026-10-01"`

  - `"google-managed-data-controls-2026-09-01"`

  - `"mcp-client-2026-11-21"`

  - `"platform-efs-attestation-2026-11-05"`

  - `"resumption-2026-10-08"`

  - `"thinking-display-titles-2026-12-01"`

  - `"user-profiles-billing-2026-10-01"`

## Returns

- `data: array of BetaPluginInstallationSetting`

  - `type: "plugin_installation_setting"`

    Always `plugin_installation_setting`.

    default: plugin_installation_setting

  - `created_at: string`

    When the target was first given a setting for this Plugin.

    format: date-time

  - `installation_preference: BetaPluginInstallationPreference`

    The setting the target holds for this Plugin. One of `required`, `auto_install`, `available`, `not_available`; a value this API does not yet name is returned as stored.

    - `"auto_install"`

    - `"available"`

    - `"not_available"`

    - `"required"`

  - `plugin_id: string`

    The Plugin's ID.

  - `target: BetaPluginInstallationTarget`

    Whose setting this is: `organization` (the Plugin's own organization-wide setting) or `rbac_group` (one RBAC Group's own setting).

    - `BetaPluginTargetOrganization object`

      - `type: "organization"`

        Every member of the organization.

        default: organization

    - `BetaPluginTargetRBACGroup object`

      - `type: "rbac_group"`

        An RBAC Group.

        default: rbac_group

      - `rbac_group_id: string`

        The RBAC Group's ID.

  - `updated_at: string`

    When its setting last changed.

    format: date-time

- `next_page: string or null`

  Token to provide in as `page` in the subsequent request to retrieve the next page of data.

## Example

```bash
curl https://api.anthropic.com/v1/organizations/plugins/$PLUGIN_ID/installation_settings \
    -H 'anthropic-version: 2026-10-21' \
    -H "Authorization: Bearer $ANTHROPIC_API_KEY"
```

### Response (200)

```json
{
  "data": [
    {
      "created_at": "2026-03-14T09:26:53.589793Z",
      "installation_preference": "auto_install",
      "plugin_id": "plugin_01JyHfbRkZvD1gW7oTqXc3Ne",
      "target": {
        "type": "organization"
      },
      "type": "plugin_installation_setting",
      "updated_at": "2026-03-14T09:26:53.589793Z"
    }
  ],
  "next_page": "page_MjAyNi0wOS0xNlQxNDowNTowOVo"
}
```