---
title: List Plugin Marketplaces
url: https://platform.claude.com/docs/en/api/beta/organization/plugin_marketplaces/list
---

# List Plugin Marketplaces

**GET** `/v1/organizations/plugin_marketplaces`

List the plugin marketplaces Plugins live in, newest first: the organization's own
and its members' personal ones.

Plugin marketplaces are created, connected to a repository and deleted in
claude.ai, not through this API. The organization's library marketplace, the
organization-owned `manual` marketplace that uploads go to when no marketplace is
named, is created the first time something is put in it and is listed from then on.

**Accepted credentials:** an Admin API key with the `read:plugins` or `read:org_audit` scope, or a Compliance Access Key with the `read:compliance_org_data` scope. That scope is accepted only while the Compliance API is enabled.

**Rate limit:** 300 requests per minute for the organization the key was created in (the parent organization, if the key has no organization of its own), shared by all Plugins API `GET` and validation requests.

The `anthropic-beta: ce-plugins-2026-09-01` header is accepted but not required. A request without it must send `anthropic-version`. The Plugins API is available to Claude Enterprise organizations only. It is not available to Claude Platform (Claude Console) organizations, or to organizations with HIPAA readiness enabled.

## Query parameters

- `limit: optional number`

  Number of items to return per page.

  Defaults to `20`. Ranges from `1` to `1000`.

  default: 20, minimum: 1, maximum: 1000

- `organization_id: optional string`

  For a `read:org_audit` or `read:compliance_org_data` key created for all of a parent organization's linked organizations: a child organization of that parent to read instead of the organization the key was created in, given as the organization's UUID or its `org_`-prefixed ID. A value that is neither returns a 400; an organization that is not a child of the key's parent, or where the Plugins API is not available, returns a 404. Any other key may pass only its own organization's ID here; another organization returns a 404. A key with no organization of its own must always pass `organization_id`.

- `owner_type: optional BetaPluginOwnerType`

  `organization` for the organization's plugin marketplaces, `user` for members' personal plugin marketplaces.

  - `"organization"`

  - `"user"`

- `page: optional string`

  Optionally set to the `next_page` token from the previous response.

  maxLength: 2048

- `source: optional BetaPluginMarketplaceSource`

  Only plugin marketplaces with this `source`: `manual` for those whose Plugins are uploaded; `github`, `gitlab` or `public_git` for those synchronized from a Git repository. `directory` (Anthropic's catalog) is never listed here.

  - `"directory"`

  - `"github"`

  - `"gitlab"`

  - `"manual"`

  - `"public_git"`

## Headers

- `"anthropic-version": optional string`

  The version of the Claude API you want to use.

  Read more about versioning and our version history [here](https://platform.claude.com/docs/en/api/versioning?sdk=http).

- `"anthropic-beta": optional array of AnthropicBeta`

  Optional header to specify the beta version(s) you want to use.

  - `string`

  - `"computer-use-2024-10-22"`

  - `"computer-use-2025-01-24"`

  - `"output-128k-2025-02-19"`

  - `"mcp-client-2025-04-04"`

  - `"mcp-client-2025-11-20"`

  - `"dev-full-thinking-2025-05-14"`

  - `"interleaved-thinking-2025-05-14"`

  - `"code-execution-2025-05-22"`

  - `"context-1m-2025-08-07"`

  - `"context-management-2025-06-27"`

  - `"model-context-window-exceeded-2025-08-26"`

  - `"fast-mode-2026-02-01"`

  - `"output-300k-2026-03-24"`

  - `"user-profiles-2026-03-24"`

  - `"user-profiles-2026-08-18"`

  - `"user-profiles-2026-09-04"`

  - `"advisor-tool-2026-03-01"`

  - `"managed-agents-2026-04-01"`

  - `"dreaming-2026-04-21"`

  - `"thinking-token-count-2026-05-13"`

  - `"server-side-fallback-2026-06-01"`

  - `"server-side-fallback-2026-07-01"`

  - `"fallback-credit-2026-06-01"`

  - `"fallback-credit-2026-07-01"`

  - `"agent-memory-2026-07-22"`

  - `"mid-conversation-tool-changes-2026-07-01"`

  - `"compact-2026-01-12"`

  - `"computer-use-2025-11-24"`

  - `"mcp-tunnels-2026-06-22"`

  - `"structured-outputs-2025-11-13"`

  - `"task-budgets-2026-03-13"`

  - `"thinking-display-updates-2026-08-18"`

  - `"mid-conversation-output-config-2026-07-01"`

  - `"thinking-binding-controls-2026-08-01"`

  - `"mid-conversation-system-clear-at-2026-08-21"`

  - `"compact-2026-09-04"`

  - `"inline-tools-2026-09-15"`

  - `"mcp-client-2026-09-15"`

  - `"ce-plugins-2026-09-01"`

  - `"spend-limit-reads-2026-09-26"`

  - `"telemetry-destinations-2026-08-11"`

  - `"webhooks-2026-10-07"`

  - `"admin-user-sign-out-2026-10-08"`

  - `"message-threads-2026-08-12"`

  - `"analytics-usage-cost-2026-08-24"`

  - `"experimental-claude-tag-2026-10-21"`

  - `"admin-ip-allowlist-2026-10-22"`

  - `"ce-claude-code-managed-settings-2026-10-06"`

  - `"ce-connectors-2026-09-16"`

  - `"ce-project-tags-2026-10-09"`

  - `"efs-2026-10-01"`

  - `"google-managed-data-controls-2026-09-01"`

  - `"mcp-client-2026-11-21"`

  - `"platform-efs-attestation-2026-11-05"`

  - `"resumption-2026-10-08"`

  - `"thinking-display-titles-2026-12-01"`

  - `"user-profiles-billing-2026-10-01"`

## Returns

- `data: array of BetaPluginMarketplace`

  - `type: "plugin_marketplace"`

    Always `plugin_marketplace`.

    default: plugin_marketplace

  - `id: string`

    The plugin marketplace's ID, prefixed `marketplace_`.

  - `created_at: string`

    RFC 3339.

    format: date-time

  - `default_installation_preference: BetaPluginInstallationPreference or null`

    Organization plugin marketplace: the organization-wide setting every Plugin in it with no setting of its own gets. Null for a member's personal plugin marketplace. One of `required`, `auto_install`, `available`, `not_available`; a value this API does not yet name is returned as stored.

    - `"auto_install"`

    - `"available"`

    - `"not_available"`

    - `"required"`

  - `last_sync_ended_at: string or null`

    RFC 3339. When the most recent synchronization attempt to finish did so, whatever its outcome; for a repository plugin marketplace no synchronization has run on yet, when it was created. Null for a plugin marketplace that is not synchronized from a repository.

    format: date-time

  - `last_sync_read_sha: string or null`

    The commit the last synchronization attempt that reached the repository read, whether or not its content was then accepted (see `sync_status`); an attempt that ends `failed_auth` or `failed_transient` leaves it unchanged. Null until an attempt has first read the repository, and for a plugin marketplace that is not synchronized from a repository.

  - `name: string`

    Fixed for the plugin marketplace's lifetime.

  - `owner: BetaPluginOwner`

    The organization, or the member whose personal plugin marketplace it is.

    - `BetaPluginOwnerOrganization object`

      - `type: "organization"`

        The Plugin lives in a plugin marketplace the organization owns.

        default: organization

    - `BetaPluginOwnerUser object`

      - `type: "user"`

        The Plugin lives in one member's personal plugin marketplace.

        default: user

      - `user_id: string`

        The member's User ID.

  - `source: BetaPluginMarketplaceSource`

    Where the plugin marketplace's Plugins come from: `manual` when they are uploaded; `github`, `gitlab` or `public_git` when they are synchronized from the Git repository the owner connected, into which nothing can be uploaded; `directory` is Anthropic's own catalog, which this API does not list. A value this API does not yet name is returned as stored.

    - `"directory"`

    - `"github"`

    - `"gitlab"`

    - `"manual"`

    - `"public_git"`

  - `sync_status: "failed_auth" or "failed_content" or "failed_limits" or 3 more or null`

    Outcome of the plugin marketplace's most recent synchronization: one of `success`, `in_progress`, `failed_content`, `failed_transient`, `failed_auth`, `failed_limits`; a value this API does not yet name is returned as stored. Null until a synchronization is first attempted — so always for a `manual` plugin marketplace.

    - `"failed_auth"`

    - `"failed_content"`

    - `"failed_limits"`

    - `"failed_transient"`

    - `"in_progress"`

    - `"success"`

- `next_page: string or null`

  Token to provide in as `page` in the subsequent request to retrieve the next page of data.

## Example

```bash
curl https://api.anthropic.com/v1/organizations/plugin_marketplaces \
    -H 'anthropic-version: 2026-10-21' \
    -H "Authorization: Bearer $ANTHROPIC_API_KEY"
```

### Response (200)

```json
{
  "data": [
    {
      "id": "marketplace_01HxQ3v9KpZ2mTn8RwLc4Ys7",
      "created_at": "2026-03-14T09:26:53.589793Z",
      "default_installation_preference": "auto_install",
      "last_sync_ended_at": "2026-03-14T09:26:53.589793Z",
      "last_sync_read_sha": "9fceb02d0ae598e95dc970b74767f19372d61af8",
      "name": "engineering-tools",
      "owner": {
        "type": "organization"
      },
      "source": "directory",
      "sync_status": "success",
      "type": "plugin_marketplace"
    }
  ],
  "next_page": "page_MjAyNi0wOS0xNlQxNDowNTowOVo"
}
```