---
title: List Plugin Shares
url: https://platform.claude.com/docs/en/api/beta/organization/plugins/shares/list
---

# List Plugin Shares

**GET** `/v1/organizations/plugins/{plugin_id}/shares`

List the shares the owner of a member-owned Plugin has given — to every member of
the organization, to an RBAC Group, or to one member — most recently granted first.

Shares are read-only in this API: members give and withdraw them in claude.ai. The
Plugin's `owner` gave each share listed. An organization-owned Plugin has installation
settings instead of shares, so this path returns 404 for one.

**Accepted credentials:** an Admin API key with the `read:plugins` or `read:org_audit` scope, or a Compliance Access Key with the `read:compliance_org_data` scope. That scope is accepted only while the Compliance API is enabled.

**Rate limit:** 300 requests per minute for the organization the key was created in (the parent organization, if the key has no organization of its own), shared by all Plugins API `GET` and validation requests.

The `anthropic-beta: ce-plugins-2026-09-01` header is accepted but not required. A request without it must send `anthropic-version`. The Plugins API is available to Claude Enterprise organizations only. It is not available to Claude Platform (Claude Console) organizations, or to organizations with HIPAA readiness enabled.

## Path parameters

- `plugin_id: string`

  ID of the Plugin (prefixed `plugin_`).

## Query parameters

- `limit: optional number`

  Number of items to return per page.

  Defaults to `20`. Ranges from `1` to `100`.

  default: 20, minimum: 1, maximum: 100

- `organization_id: optional string`

  For a `read:org_audit` or `read:compliance_org_data` key created for all of a parent organization's linked organizations: a child organization of that parent to read instead of the organization the key was created in, given as the organization's UUID or its `org_`-prefixed ID. A value that is neither returns a 400; an organization that is not a child of the key's parent, or where the Plugins API is not available, returns a 404. Any other key may pass only its own organization's ID here; another organization returns a 404. A key with no organization of its own must always pass `organization_id`.

- `page: optional string`

  Optionally set to the `next_page` token from the previous response.

  maxLength: 2048

- `target_type: optional "organization" or "organization_member" or "rbac_group"`

  Only shares with this kind of target: `organization` (every member), `rbac_group` (one RBAC Group), or `organization_member` (one member).

  - `"organization"`

  - `"organization_member"`

  - `"rbac_group"`

## Headers

- `"anthropic-version": optional string`

  The version of the Claude API you want to use.

  Read more about versioning and our version history [here](https://platform.claude.com/docs/en/api/versioning?sdk=http).

- `"anthropic-beta": optional array of AnthropicBeta`

  Optional header to specify the beta version(s) you want to use.

  - `string`

  - `"computer-use-2024-10-22"`

  - `"computer-use-2025-01-24"`

  - `"output-128k-2025-02-19"`

  - `"mcp-client-2025-04-04"`

  - `"mcp-client-2025-11-20"`

  - `"dev-full-thinking-2025-05-14"`

  - `"interleaved-thinking-2025-05-14"`

  - `"code-execution-2025-05-22"`

  - `"context-1m-2025-08-07"`

  - `"context-management-2025-06-27"`

  - `"model-context-window-exceeded-2025-08-26"`

  - `"fast-mode-2026-02-01"`

  - `"output-300k-2026-03-24"`

  - `"user-profiles-2026-03-24"`

  - `"user-profiles-2026-08-18"`

  - `"user-profiles-2026-09-04"`

  - `"advisor-tool-2026-03-01"`

  - `"managed-agents-2026-04-01"`

  - `"dreaming-2026-04-21"`

  - `"thinking-token-count-2026-05-13"`

  - `"server-side-fallback-2026-06-01"`

  - `"server-side-fallback-2026-07-01"`

  - `"fallback-credit-2026-06-01"`

  - `"fallback-credit-2026-07-01"`

  - `"agent-memory-2026-07-22"`

  - `"mid-conversation-tool-changes-2026-07-01"`

  - `"compact-2026-01-12"`

  - `"computer-use-2025-11-24"`

  - `"mcp-tunnels-2026-06-22"`

  - `"structured-outputs-2025-11-13"`

  - `"task-budgets-2026-03-13"`

  - `"thinking-display-updates-2026-08-18"`

  - `"mid-conversation-output-config-2026-07-01"`

  - `"thinking-binding-controls-2026-08-01"`

  - `"mid-conversation-system-clear-at-2026-08-21"`

  - `"compact-2026-09-04"`

  - `"inline-tools-2026-09-15"`

  - `"mcp-client-2026-09-15"`

  - `"ce-plugins-2026-09-01"`

  - `"spend-limit-reads-2026-09-26"`

  - `"telemetry-destinations-2026-08-11"`

  - `"webhooks-2026-10-07"`

  - `"admin-user-sign-out-2026-10-08"`

  - `"message-threads-2026-08-12"`

  - `"analytics-usage-cost-2026-08-24"`

  - `"experimental-claude-tag-2026-10-21"`

  - `"admin-ip-allowlist-2026-10-22"`

  - `"ce-claude-code-managed-settings-2026-10-06"`

  - `"ce-connectors-2026-09-16"`

  - `"ce-project-tags-2026-10-09"`

  - `"efs-2026-10-01"`

  - `"google-managed-data-controls-2026-09-01"`

  - `"mcp-client-2026-11-21"`

  - `"platform-efs-attestation-2026-11-05"`

  - `"resumption-2026-10-08"`

  - `"thinking-display-titles-2026-12-01"`

  - `"user-profiles-billing-2026-10-01"`

## Returns

- `data: array of BetaPluginShare`

  - `type: "plugin_share"`

    Always `plugin_share`.

    default: plugin_share

  - `granted_at: string`

    When the share was given; a share whose role is later changed in claude.ai is re-granted and carries the time of that change.

    format: date-time

  - `plugin_id: string`

    The Plugin's ID.

  - `target: BetaPluginShareTarget`

    Who the Plugin is shared with: `organization` (every member), `rbac_group` (one RBAC Group), or `organization_member` (one member).

    - `BetaPluginTargetOrganization object`

      - `type: "organization"`

        Every member of the organization.

        default: organization

    - `BetaPluginTargetRBACGroup object`

      - `type: "rbac_group"`

        An RBAC Group.

        default: rbac_group

      - `rbac_group_id: string`

        The RBAC Group's ID.

    - `BetaPluginTargetOrganizationMember object`

      - `type: "organization_member"`

        One member of the organization.

        default: organization_member

      - `user_id: string`

        The member's User ID.

- `next_page: string or null`

  Token to provide in as `page` in the subsequent request to retrieve the next page of data.

## Example

```bash
curl https://api.anthropic.com/v1/organizations/plugins/$PLUGIN_ID/shares \
    -H 'anthropic-version: 2026-10-21' \
    -H "Authorization: Bearer $ANTHROPIC_API_KEY"
```

### Response (200)

```json
{
  "data": [
    {
      "granted_at": "2026-03-14T09:26:53.589793Z",
      "plugin_id": "plugin_01JyHfbRkZvD1gW7oTqXc3Ne",
      "target": {
        "type": "organization"
      },
      "type": "plugin_share"
    }
  ],
  "next_page": "page_MjAyNi0wOS0xNlQxNDowNTowOVo"
}
```