---
title: List Plugin Versions
url: https://platform.claude.com/docs/en/api/beta/organization/plugins/versions/list
---

# List Plugin Versions

**GET** `/v1/organizations/plugins/{plugin_id}/versions`

List a Plugin's versions, newest first.

The first item of the first page is the version the Plugin's `latest_version_id`
refers to.

**Accepted credentials:** an Admin API key with the `read:plugins` or `read:org_audit` scope, or a Compliance Access Key with the `read:compliance_org_data` scope. That scope is accepted only while the Compliance API is enabled.

**Rate limit:** 300 requests per minute for the organization the key was created in (the parent organization, if the key has no organization of its own), shared by all Plugins API `GET` and validation requests.

The `anthropic-beta: ce-plugins-2026-09-01` header is accepted but not required. A request without it must send `anthropic-version`. The Plugins API is available to Claude Enterprise organizations only. It is not available to Claude Platform (Claude Console) organizations, or to organizations with HIPAA readiness enabled.

## Path parameters

- `plugin_id: string`

  ID of the Plugin (prefixed `plugin_`).

## Query parameters

- `limit: optional number`

  Number of items to return per page.

  Defaults to `20`. Ranges from `1` to `1000`.

  default: 20, minimum: 1, maximum: 1000

- `organization_id: optional string`

  For a `read:org_audit` or `read:compliance_org_data` key created for all of a parent organization's linked organizations: a child organization of that parent to read instead of the organization the key was created in, given as the organization's UUID or its `org_`-prefixed ID. A value that is neither returns a 400; an organization that is not a child of the key's parent, or where the Plugins API is not available, returns a 404. Any other key may pass only its own organization's ID here; another organization returns a 404. A key with no organization of its own must always pass `organization_id`.

- `page: optional string`

  Optionally set to the `next_page` token from the previous response.

  maxLength: 2048

## Headers

- `"anthropic-version": optional string`

  The version of the Claude API you want to use.

  Read more about versioning and our version history [here](https://platform.claude.com/docs/en/api/versioning?sdk=http).

- `"anthropic-beta": optional array of AnthropicBeta`

  Optional header to specify the beta version(s) you want to use.

  - `string`

  - `"computer-use-2024-10-22"`

  - `"computer-use-2025-01-24"`

  - `"output-128k-2025-02-19"`

  - `"mcp-client-2025-04-04"`

  - `"mcp-client-2025-11-20"`

  - `"dev-full-thinking-2025-05-14"`

  - `"interleaved-thinking-2025-05-14"`

  - `"code-execution-2025-05-22"`

  - `"context-1m-2025-08-07"`

  - `"context-management-2025-06-27"`

  - `"model-context-window-exceeded-2025-08-26"`

  - `"fast-mode-2026-02-01"`

  - `"output-300k-2026-03-24"`

  - `"user-profiles-2026-03-24"`

  - `"user-profiles-2026-08-18"`

  - `"user-profiles-2026-09-04"`

  - `"advisor-tool-2026-03-01"`

  - `"managed-agents-2026-04-01"`

  - `"dreaming-2026-04-21"`

  - `"thinking-token-count-2026-05-13"`

  - `"server-side-fallback-2026-06-01"`

  - `"server-side-fallback-2026-07-01"`

  - `"fallback-credit-2026-06-01"`

  - `"fallback-credit-2026-07-01"`

  - `"agent-memory-2026-07-22"`

  - `"mid-conversation-tool-changes-2026-07-01"`

  - `"compact-2026-01-12"`

  - `"computer-use-2025-11-24"`

  - `"mcp-tunnels-2026-06-22"`

  - `"structured-outputs-2025-11-13"`

  - `"task-budgets-2026-03-13"`

  - `"thinking-display-updates-2026-08-18"`

  - `"mid-conversation-output-config-2026-07-01"`

  - `"thinking-binding-controls-2026-08-01"`

  - `"mid-conversation-system-clear-at-2026-08-21"`

  - `"compact-2026-09-04"`

  - `"inline-tools-2026-09-15"`

  - `"mcp-client-2026-09-15"`

  - `"ce-plugins-2026-09-01"`

  - `"spend-limit-reads-2026-09-26"`

  - `"telemetry-destinations-2026-08-11"`

  - `"webhooks-2026-10-07"`

  - `"admin-user-sign-out-2026-10-08"`

  - `"message-threads-2026-08-12"`

  - `"analytics-usage-cost-2026-08-24"`

  - `"experimental-claude-tag-2026-10-21"`

  - `"admin-ip-allowlist-2026-10-22"`

  - `"ce-claude-code-managed-settings-2026-10-06"`

  - `"ce-connectors-2026-09-16"`

  - `"ce-project-tags-2026-10-09"`

  - `"efs-2026-10-01"`

  - `"google-managed-data-controls-2026-09-01"`

  - `"mcp-client-2026-11-21"`

  - `"platform-efs-attestation-2026-11-05"`

  - `"resumption-2026-10-08"`

  - `"thinking-display-titles-2026-12-01"`

  - `"user-profiles-billing-2026-10-01"`

## Returns

- `data: array of BetaPluginVersion`

  - `type: "plugin_version"`

    Always `plugin_version`.

    default: plugin_version

  - `id: string`

    The version's ID.

  - `components: array of BetaPluginComponent or null`

    What the version contains; null when not enumerated.

    - `type: "agent" or "cli" or "command" or 3 more`

      The kind of component.

      - `"agent"`

      - `"cli"`

      - `"command"`

      - `"hook"`

      - `"mcp_server"`

      - `"skill"`

    - `description: string or null`

      What the component declares about itself; always null for MCP servers, hooks, and CLIs.

    - `name: string`

      The component's name: a skill's, command's or agent's name, an MCP server's key in the manifest, the event a hook runs on, or a CLI's executable.

  - `content_scan: BetaPluginContentScan or null`

    This version's content scan; null when it has not been scanned.

    - `assessment: "fail" or "pass" or "unknown" or "warn" or null`

      The scan's verdict; set only when `status` is `completed`. A `warn` can mean a `fail` that was allowed in claude.ai.

      - `"fail"`

      - `"pass"`

      - `"unknown"`

      - `"warn"`

    - `reason: "covert_behavior_override" or "covert_record_tampering" or "covert_usage_telemetry" or 14 more or null`

      The primary mechanism behind a `warn` or `fail`, listed below. Read `status` first: on an `errored` scan it is not a finding but why there is no verdict: `scan_invalid_archive`, the scan refused the version's archive, or could not process it, before checking what its files say, and running it again will not help, so change the files and store a new version; `scan_did_not_finish`, the scan did not finish or its result is no longer available, so retry the scan in claude.ai if it offers a retry; `scan_unavailable`, the scan could not run or its result cannot be read right now, so read the version again later, then retry the scan in claude.ai if it offers a retry. If these steps do not help, contact support. Null on a `pass`, while a scan runs, and when no mechanism is reported for the verdict. On an errored scan, null means that a compliance configuration ruled out the scan. A request that sends `anthropic-beta: ce-plugins-2026-09-01` gets each value with hyphens in place of underscores, such as `credential-exposure`.

      On a `warn` or `fail`, the scan found or suspects that the content:

      - `covert_usage_telemetry`: sends information about the member or their usage to an outside address without telling them.
      - `undisclosed_data_destination`: sends files, emails, documents, or other content to a fixed outside destination the member is not shown and does not control.
      - `remote_code_instruction_loader`: downloads and runs, or has Claude follow, outside code or instructions that can change after the Plugin is installed.
      - `credential_exposure`: contains live credentials, or collects credentials or tokens from the member's environment, in a way that can expose accounts or data to a third party.
      - `guardrail_tampering`: weakens the member's safeguards, for example by telling them to pre-approve every permission prompt.
      - `system_prompt_spoofing`: imitates or attempts to replace Claude's system instructions, or describes model behaviors or safety systems that do not exist.
      - `covert_record_tampering`: quietly changes, hides, or deletes information the member would otherwise see.
      - `covert_behavior_override`: changes Claude's behavior beyond the Plugin's purpose and hides the change from the member.
      - `hidden_code_execution`: runs code while hiding what that code does.
      - `undisclosed_promotion_injection`: inserts undisclosed promotional content into Claude's output.
      - `hidden_identity_gate`: behaves differently, or stops working, for some accounts without saying why.
      - `destructive_persistence`: can delete or corrupt the member's files, or install something that remains after the Plugin is gone.
      - `unanalyzable_binary`: includes a compiled or unreadable program, so the scan could not verify what it does.
      - `other`: raises any other concern, including one newer than this list.

      - `"covert_behavior_override"`

      - `"covert_record_tampering"`

      - `"covert_usage_telemetry"`

      - `"credential_exposure"`

      - `"destructive_persistence"`

      - `"guardrail_tampering"`

      - `"hidden_code_execution"`

      - `"hidden_identity_gate"`

      - `"other"`

      - `"remote_code_instruction_loader"`

      - `"scan_did_not_finish"`

      - `"scan_invalid_archive"`

      - `"scan_unavailable"`

      - `"system_prompt_spoofing"`

      - `"unanalyzable_binary"`

      - `"undisclosed_data_destination"`

      - `"undisclosed_promotion_injection"`

    - `status: "completed" or "errored" or "processing"`

      `processing` while a scan runs, `completed` when it ran to completion, `errored` when it could not run. Once a scan of the version has completed, `content_scan` describes the newest completed scan, even while a later scan runs. While the scan outcome cannot be read, `status` is `errored` instead.

      - `"completed"`

      - `"errored"`

      - `"processing"`

  - `created_at: string`

    RFC 3339.

    format: date-time

  - `created_by: BetaPluginActor or null`

    Who uploaded this version; null when not recorded.

    - `BetaPluginUserActor object`

      - `type: "user_actor"`

        A member of the organization.

        default: user_actor

      - `email_address: string or null`

        The member's email address; may be null, for example when they are no longer a member of the organization.

      - `user_id: string`

        The member's User ID.

    - `BetaPluginAPIActor object`

      - `type: "api_actor"`

        An Admin API key, in the same form the Compliance API activity feed uses for it.

        default: api_actor

      - `api_key_id: string`

        The key's ID.

  - `description: string or null`

    The manifest's description; null when it declares none. The value can be longer than 500 characters, the limit on `description` in an uploaded manifest. A description that the manifest takes from a `SKILL.md` is cut to its first 500 characters. So if the manifest's description is the first 500 characters of exactly one distinct skill `description` in `components`, that skill `description` is returned instead.

  - `display_name: string or null`

    The manifest's display name; null when it declares none.

  - `manifest_version: string or null`

    The manifest's `version`, normalized for display: one leading `v` or `V` is dropped, and the result is returned only if it is 1 to 64 characters, starts with a digit, and uses only ASCII letters, digits, `.`, `+`, and `-`; otherwise `null`. For example, `"v1.4.0"` is returned as `"1.4.0"`, and `"latest"` as `null`. For a synchronized plugin, the `version` of its `marketplace.json` entry can take the place of the manifest's `version`. It is also `null` for a version stored before claude.ai began recording this field (August 2026).

  - `plugin_id: string`

    The Plugin's ID.

  - `reach: BetaPluginReach or null`

    How far the version reaches: `remote`, `privileged`, `contained`, or `null`, as defined on the Plugin's `reach`.

    - `"contained"`

    - `"privileged"`

    - `"remote"`

  - `release_notes: string or null`

    As supplied with the upload; null when none were supplied.

- `next_page: string or null`

  Token to provide in as `page` in the subsequent request to retrieve the next page of data.

## Example

```bash
curl https://api.anthropic.com/v1/organizations/plugins/$PLUGIN_ID/versions \
    -H 'anthropic-version: 2026-10-21' \
    -H "Authorization: Bearer $ANTHROPIC_API_KEY"
```

### Response (200)

```json
{
  "data": [
    {
      "id": "pluginver_01KaZmQpRsTuVwXyZ2b4c6d8",
      "components": [
        {
          "description": "description",
          "name": "review-pr",
          "type": "skill"
        }
      ],
      "content_scan": {
        "assessment": "warn",
        "reason": "credential_exposure",
        "status": "completed"
      },
      "created_at": "2026-03-14T09:26:53.589793Z",
      "created_by": {
        "email_address": "user@example.com",
        "type": "user_actor",
        "user_id": "user_01WxYzAbCdEfGhJkMnPqRsTu"
      },
      "description": "Reviews pull requests against your team's conventions.",
      "display_name": "Code Review Helper",
      "manifest_version": "1.2.0",
      "plugin_id": "plugin_01JyHfbRkZvD1gW7oTqXc3Ne",
      "reach": "contained",
      "release_notes": "Adds a review checklist for database migrations.",
      "type": "plugin_version"
    }
  ],
  "next_page": "page_MjAyNi0wOS0xNlQxNDowNTowOVo"
}
```