---
title: List Plugins
url: https://platform.claude.com/docs/en/api/beta/organization/plugins/list
---

# List Plugins

**GET** `/v1/organizations/plugins`

List the Plugins created under the organization, newest first: those in the
organization's own plugin marketplaces and those in members' personal plugin
marketplaces.

Plugins in members' personal marketplaces are listed with the same detail as the
organization's own, and their files can be downloaded through the version archive
endpoint. Those downloads can be recorded on the Compliance API activity feed; the
version archive endpoint says when.

**Accepted credentials:** an Admin API key with the `read:plugins` or `read:org_audit` scope, or a Compliance Access Key with the `read:compliance_org_data` scope. That scope is accepted only while the Compliance API is enabled.

**Rate limit:** 300 requests per minute for the organization the key was created in (the parent organization, if the key has no organization of its own), shared by all Plugins API `GET` and validation requests.

The `anthropic-beta: ce-plugins-2026-09-01` header is accepted but not required. A request without it must send `anthropic-version`. The Plugins API is available to Claude Enterprise organizations only. It is not available to Claude Platform (Claude Console) organizations, or to organizations with HIPAA readiness enabled.

## Query parameters

- `"created_at[gt]": optional string`

  RFC 3339 timestamp bound; combine [gte], [gt], [lte], [lt].

  format: date-time

- `"created_at[gte]": optional string`

  RFC 3339 timestamp bound; combine [gte], [gt], [lte], [lt].

  format: date-time

- `"created_at[lt]": optional string`

  RFC 3339 timestamp bound; combine [gte], [gt], [lte], [lt].

  format: date-time

- `"created_at[lte]": optional string`

  RFC 3339 timestamp bound; combine [gte], [gt], [lte], [lt].

  format: date-time

- `limit: optional number`

  Number of items to return per page.

  Defaults to `20`. Ranges from `1` to `100`.

  default: 20, minimum: 1, maximum: 100

- `marketplace_id: optional string`

  Only Plugins in this plugin marketplace (prefixed `marketplace_`).

- `organization_id: optional string`

  For a `read:org_audit` or `read:compliance_org_data` key created for all of a parent organization's linked organizations: a child organization of that parent to read instead of the organization the key was created in, given as the organization's UUID or its `org_`-prefixed ID. A value that is neither returns a 400; an organization that is not a child of the key's parent, or where the Plugins API is not available, returns a 404. Any other key may pass only its own organization's ID here; another organization returns a 404. A key with no organization of its own must always pass `organization_id`.

- `owner_type: optional BetaPluginOwnerType`

  `organization` for Plugins in the organization's plugin marketplaces, `user` for Plugins in members' personal plugin marketplaces.

  - `"organization"`

  - `"user"`

- `owner_user_id: optional string`

  Only Plugins in this member's personal plugin marketplaces (prefixed `user_`); a removed member's ID is accepted.

- `page: optional string`

  Optionally set to the `next_page` token from the previous response.

  maxLength: 2048

## Headers

- `"anthropic-version": optional string`

  The version of the Claude API you want to use.

  Read more about versioning and our version history [here](https://platform.claude.com/docs/en/api/versioning?sdk=http).

- `"anthropic-beta": optional array of AnthropicBeta`

  Optional header to specify the beta version(s) you want to use.

  - `string`

  - `"computer-use-2024-10-22"`

  - `"computer-use-2025-01-24"`

  - `"output-128k-2025-02-19"`

  - `"mcp-client-2025-04-04"`

  - `"mcp-client-2025-11-20"`

  - `"dev-full-thinking-2025-05-14"`

  - `"interleaved-thinking-2025-05-14"`

  - `"code-execution-2025-05-22"`

  - `"context-1m-2025-08-07"`

  - `"context-management-2025-06-27"`

  - `"model-context-window-exceeded-2025-08-26"`

  - `"fast-mode-2026-02-01"`

  - `"output-300k-2026-03-24"`

  - `"user-profiles-2026-03-24"`

  - `"user-profiles-2026-08-18"`

  - `"user-profiles-2026-09-04"`

  - `"advisor-tool-2026-03-01"`

  - `"managed-agents-2026-04-01"`

  - `"dreaming-2026-04-21"`

  - `"thinking-token-count-2026-05-13"`

  - `"server-side-fallback-2026-06-01"`

  - `"server-side-fallback-2026-07-01"`

  - `"fallback-credit-2026-06-01"`

  - `"fallback-credit-2026-07-01"`

  - `"agent-memory-2026-07-22"`

  - `"mid-conversation-tool-changes-2026-07-01"`

  - `"compact-2026-01-12"`

  - `"computer-use-2025-11-24"`

  - `"mcp-tunnels-2026-06-22"`

  - `"structured-outputs-2025-11-13"`

  - `"task-budgets-2026-03-13"`

  - `"thinking-display-updates-2026-08-18"`

  - `"mid-conversation-output-config-2026-07-01"`

  - `"thinking-binding-controls-2026-08-01"`

  - `"mid-conversation-system-clear-at-2026-08-21"`

  - `"compact-2026-09-04"`

  - `"inline-tools-2026-09-15"`

  - `"mcp-client-2026-09-15"`

  - `"ce-plugins-2026-09-01"`

  - `"spend-limit-reads-2026-09-26"`

  - `"telemetry-destinations-2026-08-11"`

  - `"webhooks-2026-10-07"`

  - `"admin-user-sign-out-2026-10-08"`

  - `"message-threads-2026-08-12"`

  - `"analytics-usage-cost-2026-08-24"`

  - `"experimental-claude-tag-2026-10-21"`

  - `"admin-ip-allowlist-2026-10-22"`

  - `"ce-claude-code-managed-settings-2026-10-06"`

  - `"ce-connectors-2026-09-16"`

  - `"ce-project-tags-2026-10-09"`

  - `"efs-2026-10-01"`

  - `"google-managed-data-controls-2026-09-01"`

  - `"mcp-client-2026-11-21"`

  - `"platform-efs-attestation-2026-11-05"`

  - `"resumption-2026-10-08"`

  - `"thinking-display-titles-2026-12-01"`

  - `"user-profiles-billing-2026-10-01"`

## Returns

- `data: array of BetaPlugin`

  - `type: "plugin"`

    Always `plugin`.

    default: plugin

  - `id: string`

    The Plugin's ID.

  - `components: array of BetaPluginComponent or null`

    What the served version contains; null when not enumerated.

    - `type: "agent" or "cli" or "command" or 3 more`

      The kind of component.

      - `"agent"`

      - `"cli"`

      - `"command"`

      - `"hook"`

      - `"mcp_server"`

      - `"skill"`

    - `description: string or null`

      What the component declares about itself; always null for MCP servers, hooks, and CLIs.

    - `name: string`

      The component's name: a skill's, command's or agent's name, an MCP server's key in the manifest, the event a hook runs on, or a CLI's executable.

  - `content_scan: BetaPluginContentScan or null`

    The served version's content scan; null when it has not been scanned.

    - `assessment: "fail" or "pass" or "unknown" or "warn" or null`

      The scan's verdict; set only when `status` is `completed`. A `warn` can mean a `fail` that was allowed in claude.ai.

      - `"fail"`

      - `"pass"`

      - `"unknown"`

      - `"warn"`

    - `reason: "covert_behavior_override" or "covert_record_tampering" or "covert_usage_telemetry" or 14 more or null`

      The primary mechanism behind a `warn` or `fail`, listed below. Read `status` first: on an `errored` scan it is not a finding but why there is no verdict: `scan_invalid_archive`, the scan refused the version's archive, or could not process it, before checking what its files say, and running it again will not help, so change the files and store a new version; `scan_did_not_finish`, the scan did not finish or its result is no longer available, so retry the scan in claude.ai if it offers a retry; `scan_unavailable`, the scan could not run or its result cannot be read right now, so read the version again later, then retry the scan in claude.ai if it offers a retry. If these steps do not help, contact support. Null on a `pass`, while a scan runs, and when no mechanism is reported for the verdict. On an errored scan, null means that a compliance configuration ruled out the scan. A request that sends `anthropic-beta: ce-plugins-2026-09-01` gets each value with hyphens in place of underscores, such as `credential-exposure`.

      On a `warn` or `fail`, the scan found or suspects that the content:

      - `covert_usage_telemetry`: sends information about the member or their usage to an outside address without telling them.
      - `undisclosed_data_destination`: sends files, emails, documents, or other content to a fixed outside destination the member is not shown and does not control.
      - `remote_code_instruction_loader`: downloads and runs, or has Claude follow, outside code or instructions that can change after the Plugin is installed.
      - `credential_exposure`: contains live credentials, or collects credentials or tokens from the member's environment, in a way that can expose accounts or data to a third party.
      - `guardrail_tampering`: weakens the member's safeguards, for example by telling them to pre-approve every permission prompt.
      - `system_prompt_spoofing`: imitates or attempts to replace Claude's system instructions, or describes model behaviors or safety systems that do not exist.
      - `covert_record_tampering`: quietly changes, hides, or deletes information the member would otherwise see.
      - `covert_behavior_override`: changes Claude's behavior beyond the Plugin's purpose and hides the change from the member.
      - `hidden_code_execution`: runs code while hiding what that code does.
      - `undisclosed_promotion_injection`: inserts undisclosed promotional content into Claude's output.
      - `hidden_identity_gate`: behaves differently, or stops working, for some accounts without saying why.
      - `destructive_persistence`: can delete or corrupt the member's files, or install something that remains after the Plugin is gone.
      - `unanalyzable_binary`: includes a compiled or unreadable program, so the scan could not verify what it does.
      - `other`: raises any other concern, including one newer than this list.

      - `"covert_behavior_override"`

      - `"covert_record_tampering"`

      - `"covert_usage_telemetry"`

      - `"credential_exposure"`

      - `"destructive_persistence"`

      - `"guardrail_tampering"`

      - `"hidden_code_execution"`

      - `"hidden_identity_gate"`

      - `"other"`

      - `"remote_code_instruction_loader"`

      - `"scan_did_not_finish"`

      - `"scan_invalid_archive"`

      - `"scan_unavailable"`

      - `"system_prompt_spoofing"`

      - `"unanalyzable_binary"`

      - `"undisclosed_data_destination"`

      - `"undisclosed_promotion_injection"`

    - `status: "completed" or "errored" or "processing"`

      `processing` while a scan runs, `completed` when it ran to completion, `errored` when it could not run. Once a scan of the version has completed, `content_scan` describes the newest completed scan, even while a later scan runs. While the scan outcome cannot be read, `status` is `errored` instead.

      - `"completed"`

      - `"errored"`

      - `"processing"`

  - `created_at: string`

    RFC 3339.

    format: date-time

  - `created_by: BetaPluginActor or null`

    Who created the Plugin; null when no creator is recorded.

    - `BetaPluginUserActor object`

      - `type: "user_actor"`

        A member of the organization.

        default: user_actor

      - `email_address: string or null`

        The member's email address; may be null, for example when they are no longer a member of the organization.

      - `user_id: string`

        The member's User ID.

    - `BetaPluginAPIActor object`

      - `type: "api_actor"`

        An Admin API key, in the same form the Compliance API activity feed uses for it.

        default: api_actor

      - `api_key_id: string`

        The key's ID.

  - `description: string or null`

    The served version's description.

  - `display_name: string or null`

    The served version's display name.

  - `latest_version_id: string`

    The newest version.

  - `manifest_version: string or null`

    The served version's manifest `version`, normalized for display, or `null` (the Plugin Version's `manifest_version` says how and when).

  - `marketplace_id: string`

    The ID of the plugin marketplace the Plugin lives in.

  - `name: string`

    Lowercase identifier, unique within its plugin marketplace. Fixed for an organization-owned Plugin's lifetime; a member-owned Plugin's changes when its owner renames it in claude.ai, while its `id` stays the same.

  - `organization_installation_preference: BetaPluginInstallationPreference or null`

    Organization-owned Plugin: the organization-wide installation setting every member gets unless an RBAC Group they belong to holds its own — the Plugin's own setting, or its plugin marketplace's default. Null for a member-owned Plugin, which has shares instead. One of `required`, `auto_install`, `available`, `not_available`; a value this API does not yet name is returned as stored.

    - `"auto_install"`

    - `"available"`

    - `"not_available"`

    - `"required"`

  - `organization_installation_preference_inherited: boolean or null`

    Organization-owned Plugin: true while it has no organization-wide setting of its own and `organization_installation_preference` is its plugin marketplace's default. Null for a member-owned Plugin.

  - `owner: BetaPluginOwner`

    Who owns the Plugin: the organization, or the member whose personal plugin marketplace it lives in.

    - `BetaPluginOwnerOrganization object`

      - `type: "organization"`

        The Plugin lives in a plugin marketplace the organization owns.

        default: organization

    - `BetaPluginOwnerUser object`

      - `type: "user"`

        The Plugin lives in one member's personal plugin marketplace.

        default: user

      - `user_id: string`

        The member's User ID.

  - `reach: BetaPluginReach or null`

    How far the served version reaches, or `null` if it is not classified.

    `remote` means it declares an MCP server or a CLI, or something that counts as one. `privileged` means it is not `remote`, but declares a hook (of any type, even one that posts to a URL), monitor, language server, Claude Code workflow (any file in a `workflows/` folder at its root counts as one), or settings, or has a skill, command, or other Markdown file whose frontmatter pre-approves tools (`allowed-tools` with any value other than an empty one or one that names only `AskUserQuestion`, `TodoWrite`, and `ToolSearch`). It is also `privileged` if it is not `remote` and the text of any of its skills or commands contains a shell command marked with `!`, because Claude Code can run such a command when it loads that text. The same is true of text that could become such a command when an argument or a plugin option is filled in. Text in other Markdown files can count too, for example in any file named `SKILL.md`, or in every Markdown file if the server cannot tell which ones Claude Code would load. Otherwise it is `contained`.

    If the frontmatter or text of a skill, command, or other Markdown file that could change the value could not be read, or was past a size limit, the version is `null` or `privileged` (or `remote`, if something else it declares makes it `remote`), not `contained`. The value is normally worked out when a version is stored, under the rules of that time, so an older version can be `null`, `contained` where the same files stored today would be `privileged`, `remote`, or `null`, or `privileged` where they would be `contained` or `remote`.

    - `"contained"`

    - `"privileged"`

    - `"remote"`

  - `served_version_id: string`

    The version claude.ai serves to members.

  - `served_version_pinned: boolean`

    True once the served version has been pinned, through Update Plugin or in claude.ai. While false, a new version normally becomes the served version when it is stored. While the newest version is not the served version, as when a version saved in claude.ai is waiting for its content scan, `served_version_id` differs from `latest_version_id`.

  - `updated_at: string`

    RFC 3339. Moves on a served-version change (including pinning an unpinned Plugin to the version it already serves) and, normally, on a new version. A version saved in claude.ai that waits for its content scan moves it when it becomes the served version, and not necessarily when it is stored. A change to the Plugin's installation settings or shares does not move it.

    format: date-time

- `next_page: string or null`

  Token to provide in as `page` in the subsequent request to retrieve the next page of data. A page may hold fewer than `limit` Plugins, even none, while this is set; keep following it until it is null.

## Example

```bash
curl https://api.anthropic.com/v1/organizations/plugins \
    -H 'anthropic-version: 2026-10-21' \
    -H "Authorization: Bearer $ANTHROPIC_API_KEY"
```

### Response (200)

```json
{
  "data": [
    {
      "id": "plugin_01JyHfbRkZvD1gW7oTqXc3Ne",
      "components": [
        {
          "description": "description",
          "name": "review-pr",
          "type": "skill"
        }
      ],
      "content_scan": {
        "assessment": "warn",
        "reason": "credential_exposure",
        "status": "completed"
      },
      "created_at": "2026-03-14T09:26:53.589793Z",
      "created_by": {
        "email_address": "user@example.com",
        "type": "user_actor",
        "user_id": "user_01WxYzAbCdEfGhJkMnPqRsTu"
      },
      "description": "Reviews pull requests against your team's conventions.",
      "display_name": "Code Review Helper",
      "latest_version_id": "pluginver_01KaZmQpRsTuVwXyZ2b4c6d8",
      "manifest_version": "1.2.0",
      "marketplace_id": "marketplace_01HxQ3v9KpZ2mTn8RwLc4Ys7",
      "name": "code-review-helper",
      "organization_installation_preference": "auto_install",
      "organization_installation_preference_inherited": true,
      "owner": {
        "type": "organization"
      },
      "reach": "contained",
      "served_version_id": "pluginver_01K9wPcHd4Rm2Tx8Vq6Ln3Sb",
      "served_version_pinned": true,
      "type": "plugin",
      "updated_at": "2026-03-14T09:26:53.589793Z"
    }
  ],
  "next_page": "page_MjAyNi0wOS0xNlQxNDowNTowOVo"
}
```