---
title: List Project Tag Keys
url: https://platform.claude.com/docs/en/api/beta/organization/apps/project_tag_keys/list
---

# List Project Tag Keys

**GET** `/v1/organizations/apps/project_tag_keys`

List the organization's tag keys, newest first.

**Accepted credentials:** an organization-level Admin API key with the `read:project_tags` scope.

Every request must include the beta header `anthropic-beta: ce-project-tags-2026-10-09`. The SDKs and the `ant` CLI send it for you. A request without it, or from an organization that doesn't have access to project tags, returns `404`. The Admin API for project tags is in beta for eligible Claude Enterprise organizations. See [Before you begin](https://platform.claude.com/docs/en/manage-claude/project-tags?sdk=http#before-you-begin).

## Query parameters

- `include_archived: optional boolean`

  Whether to include archived tag keys. Defaults to `false`.

  default: false

- `limit: optional number`

  Number of items to return per page.

  Defaults to `20`. Ranges from `1` to `1000`.

  default: 20, minimum: 1, maximum: 1000

- `page: optional string`

  Cursor from the previous response's `next_page`. Send it with the same `include_archived` as that request. Otherwise, the request returns `400`.

  maxLength: 1024

## Headers

- `"anthropic-version": optional string`

  The version of the Claude API you want to use.

  Read more about versioning and our version history [here](https://platform.claude.com/docs/en/api/versioning?sdk=http).

- `"anthropic-beta": array of AnthropicBeta`

  This endpoint is in beta: requests must send `ce-project-tags-2026-10-09` in this header.

  - `string`

  - `"computer-use-2024-10-22"`

  - `"computer-use-2025-01-24"`

  - `"output-128k-2025-02-19"`

  - `"mcp-client-2025-04-04"`

  - `"mcp-client-2025-11-20"`

  - `"dev-full-thinking-2025-05-14"`

  - `"interleaved-thinking-2025-05-14"`

  - `"code-execution-2025-05-22"`

  - `"context-1m-2025-08-07"`

  - `"context-management-2025-06-27"`

  - `"model-context-window-exceeded-2025-08-26"`

  - `"fast-mode-2026-02-01"`

  - `"output-300k-2026-03-24"`

  - `"user-profiles-2026-03-24"`

  - `"user-profiles-2026-08-18"`

  - `"user-profiles-2026-09-04"`

  - `"advisor-tool-2026-03-01"`

  - `"managed-agents-2026-04-01"`

  - `"dreaming-2026-04-21"`

  - `"thinking-token-count-2026-05-13"`

  - `"server-side-fallback-2026-06-01"`

  - `"server-side-fallback-2026-07-01"`

  - `"fallback-credit-2026-06-01"`

  - `"fallback-credit-2026-07-01"`

  - `"agent-memory-2026-07-22"`

  - `"mid-conversation-tool-changes-2026-07-01"`

  - `"compact-2026-01-12"`

  - `"computer-use-2025-11-24"`

  - `"mcp-tunnels-2026-06-22"`

  - `"structured-outputs-2025-11-13"`

  - `"task-budgets-2026-03-13"`

  - `"thinking-display-updates-2026-08-18"`

  - `"mid-conversation-output-config-2026-07-01"`

  - `"thinking-binding-controls-2026-08-01"`

  - `"mid-conversation-system-clear-at-2026-08-21"`

  - `"compact-2026-09-04"`

  - `"inline-tools-2026-09-15"`

  - `"mcp-client-2026-09-15"`

  - `"ce-plugins-2026-09-01"`

  - `"spend-limit-reads-2026-09-26"`

  - `"telemetry-destinations-2026-08-11"`

  - `"webhooks-2026-10-07"`

  - `"admin-user-sign-out-2026-10-08"`

  - `"message-threads-2026-08-12"`

  - `"analytics-usage-cost-2026-08-24"`

  - `"experimental-claude-tag-2026-10-21"`

  - `"admin-ip-allowlist-2026-10-22"`

  - `"ce-claude-code-managed-settings-2026-10-06"`

  - `"ce-connectors-2026-09-16"`

  - `"ce-project-tags-2026-10-09"`

  - `"efs-2026-10-01"`

  - `"google-managed-data-controls-2026-09-01"`

  - `"mcp-client-2026-11-21"`

  - `"platform-efs-attestation-2026-11-05"`

  - `"resumption-2026-10-08"`

  - `"thinking-display-titles-2026-12-01"`

  - `"user-profiles-billing-2026-10-01"`

## Returns

- `data: array of BetaProjectTagKey`

  Tag keys on this page, newest first.

  - `type: "project_tag_key"`

    Object type. Always `project_tag_key`.

    default: project_tag_key

  - `id: string`

    ID of the tag key (prefixed `tkey_`).

  - `allow_any_value: boolean`

    Whether a project can be given a value that is not on the key's list. If `true`, it can be given any valid value except the key's archived listed values. If `false`, it can be given only the key's active listed values.

  - `allow_on_chats_and_sessions: boolean`

    Whether the tag key is also allowed on chats and sessions. Always `false` while the key is archived.

  - `archived_at: string or null`

    RFC 3339 datetime at which the tag key was archived, or `null` while it is active.

    format: date-time

  - `created_at: string`

    RFC 3339 datetime at which the tag key was created.

    format: date-time

  - `key: string`

    The key's name, as it appears in a project's `tags`.

- `next_page: string or null`

  Opaque cursor for the next page, or `null` if there are no more results. Pass it as `page`.

## Errors

Any method can also return the general [HTTP errors](https://platform.claude.com/docs/en/api/errors?sdk=http).

Each code below is the value of `error.details.error_code` in the response body.

- `cmek_key_disabled` (HTTP status 400)

  The workspace's customer-managed encryption key is disabled or revoked. Re-enable the key, then retry.

- `sandbox_egress_restricted` (HTTP status 403)

  The request came from a Claude sandbox with restricted network access, which is not allowed to make this request. Send it from outside the sandbox, or from a sandbox with unrestricted network access.

## Example

```bash
curl https://api.anthropic.com/v1/organizations/apps/project_tag_keys \
    -H 'anthropic-version: 2026-10-21' \
    -H 'anthropic-beta: ce-project-tags-2026-10-09' \
    -H "Authorization: Bearer $ANTHROPIC_API_KEY"
```

### Response (200)

```json
{
  "data": [
    {
      "id": "id",
      "allow_any_value": true,
      "allow_on_chats_and_sessions": true,
      "archived_at": "2019-12-27T18:11:19.117Z",
      "created_at": "2019-12-27T18:11:19.117Z",
      "key": "key",
      "type": "project_tag_key"
    }
  ],
  "next_page": "next_page"
}
```