---
title: List Project Tag Values
url: https://platform.claude.com/docs/en/api/beta/organization/apps/project_tag_keys/values/list
---

# List Project Tag Values

**GET** `/v1/organizations/apps/project_tag_keys/{project_tag_key_id}/values`

List the values on a tag key's list, ordered by their lower-case form.

If the key's `allow_any_value` is `true`, the request returns a `400` with error code `tag_key_not_list`, even if the key still has a list from before it was switched to allow any value.

**Accepted credentials:** an organization-level Admin API key with the `read:project_tags` scope.

Every request must include the beta header `anthropic-beta: ce-project-tags-2026-10-09`. The SDKs and the `ant` CLI send it for you. A request without it, or from an organization that doesn't have access to project tags, returns `404`. The Admin API for project tags is in beta for eligible Claude Enterprise organizations. See [Before you begin](https://platform.claude.com/docs/en/manage-claude/project-tags?sdk=http#before-you-begin).

## Path parameters

- `project_tag_key_id: string`

  ID of the tag key (prefixed `tkey_`).

## Query parameters

- `include_archived: optional boolean`

  Whether to include archived values. Defaults to `false`.

  default: false

- `limit: optional number`

  Number of items to return per page.

  Defaults to `20`. Ranges from `1` to `100`.

  default: 20, minimum: 1, maximum: 100

- `page: optional string`

  Cursor from the previous response's `next_page`. Send it with the same `include_archived` and `prefix` as that request. Otherwise, the request returns `400`.

  maxLength: 48000

- `prefix: optional string`

  Only return values that begin with this text, ignoring letter case. Must be 1 to 256 characters.

  minLength: 1, maxLength: 256

## Headers

- `"anthropic-version": optional string`

  The version of the Claude API you want to use.

  Read more about versioning and our version history [here](https://platform.claude.com/docs/en/api/versioning?sdk=http).

- `"anthropic-beta": array of AnthropicBeta`

  This endpoint is in beta: requests must send `ce-project-tags-2026-10-09` in this header.

  - `string`

  - `"computer-use-2024-10-22"`

  - `"computer-use-2025-01-24"`

  - `"output-128k-2025-02-19"`

  - `"mcp-client-2025-04-04"`

  - `"mcp-client-2025-11-20"`

  - `"dev-full-thinking-2025-05-14"`

  - `"interleaved-thinking-2025-05-14"`

  - `"code-execution-2025-05-22"`

  - `"context-1m-2025-08-07"`

  - `"context-management-2025-06-27"`

  - `"model-context-window-exceeded-2025-08-26"`

  - `"fast-mode-2026-02-01"`

  - `"output-300k-2026-03-24"`

  - `"user-profiles-2026-03-24"`

  - `"user-profiles-2026-08-18"`

  - `"user-profiles-2026-09-04"`

  - `"advisor-tool-2026-03-01"`

  - `"managed-agents-2026-04-01"`

  - `"dreaming-2026-04-21"`

  - `"thinking-token-count-2026-05-13"`

  - `"server-side-fallback-2026-06-01"`

  - `"server-side-fallback-2026-07-01"`

  - `"fallback-credit-2026-06-01"`

  - `"fallback-credit-2026-07-01"`

  - `"agent-memory-2026-07-22"`

  - `"mid-conversation-tool-changes-2026-07-01"`

  - `"compact-2026-01-12"`

  - `"computer-use-2025-11-24"`

  - `"mcp-tunnels-2026-06-22"`

  - `"structured-outputs-2025-11-13"`

  - `"task-budgets-2026-03-13"`

  - `"thinking-display-updates-2026-08-18"`

  - `"mid-conversation-output-config-2026-07-01"`

  - `"thinking-binding-controls-2026-08-01"`

  - `"mid-conversation-system-clear-at-2026-08-21"`

  - `"compact-2026-09-04"`

  - `"inline-tools-2026-09-15"`

  - `"mcp-client-2026-09-15"`

  - `"ce-plugins-2026-09-01"`

  - `"spend-limit-reads-2026-09-26"`

  - `"telemetry-destinations-2026-08-11"`

  - `"webhooks-2026-10-07"`

  - `"admin-user-sign-out-2026-10-08"`

  - `"message-threads-2026-08-12"`

  - `"analytics-usage-cost-2026-08-24"`

  - `"experimental-claude-tag-2026-10-21"`

  - `"admin-ip-allowlist-2026-10-22"`

  - `"ce-claude-code-managed-settings-2026-10-06"`

  - `"ce-connectors-2026-09-16"`

  - `"ce-project-tags-2026-10-09"`

  - `"efs-2026-10-01"`

  - `"google-managed-data-controls-2026-09-01"`

  - `"mcp-client-2026-11-21"`

  - `"platform-efs-attestation-2026-11-05"`

  - `"resumption-2026-10-08"`

  - `"thinking-display-titles-2026-12-01"`

  - `"user-profiles-billing-2026-10-01"`

## Returns

- `data: array of BetaProjectTagValue`

  Listed values on this page, ordered by their lower-case form.

  - `type: "project_tag_value"`

    Object type. Always `project_tag_value`.

    default: project_tag_value

  - `archived_at: string or null`

    RFC 3339 datetime at which the value was archived, or `null` while it is active.

    format: date-time

  - `created_at: string`

    RFC 3339 datetime at which the tag key first had this value, whether it was added to the list or set on a project.

    format: date-time

  - `project_tag_key_id: string`

    ID of the tag key the value belongs to (prefixed `tkey_`).

  - `value: string`

    The value's text. Unique within its tag key and matched exactly, including letter case.

- `next_page: string or null`

  Opaque cursor for the next page, or `null` if there are no more results. Pass it as `page`.

## Errors

Any method can also return the general [HTTP errors](https://platform.claude.com/docs/en/api/errors?sdk=http).

Each code below is the value of `error.details.error_code` in the response body.

- `cmek_key_disabled` (HTTP status 400)

  The workspace's customer-managed encryption key is disabled or revoked. Re-enable the key, then retry.

- `tag_key_not_list` (HTTP status 400)

  The tag key accepts any value, so this API does not list its values or add values to it. An owner can switch it to a list in claude.ai's settings.

- `sandbox_egress_restricted` (HTTP status 403)

  The request came from a Claude sandbox with restricted network access, which is not allowed to make this request. Send it from outside the sandbox, or from a sandbox with unrestricted network access.

## Example

```bash
curl https://api.anthropic.com/v1/organizations/apps/project_tag_keys/$PROJECT_TAG_KEY_ID/values \
    -H 'anthropic-version: 2026-10-21' \
    -H 'anthropic-beta: ce-project-tags-2026-10-09' \
    -H "Authorization: Bearer $ANTHROPIC_API_KEY"
```

### Response (200)

```json
{
  "data": [
    {
      "archived_at": "2019-12-27T18:11:19.117Z",
      "created_at": "2019-12-27T18:11:19.117Z",
      "project_tag_key_id": "project_tag_key_id",
      "type": "project_tag_value",
      "value": "value"
    }
  ],
  "next_page": "next_page"
}
```