---
title: List RBAC Group Claude Code Managed Settings
url: https://platform.claude.com/docs/en/api/beta/organization/claude_code/managed_settings/rbac_groups/list
---

# List RBAC Group Claude Code Managed Settings

**GET** `/v1/organizations/claude_code/managed_settings/rbac_groups`

List the RBAC Groups that have Claude Code managed settings, highest precedence first.

Each entry gives the group's status and timestamps, not its settings. The list includes deleted groups that still have settings, and leaves out the default settings. If the order changes between pages, the request returns `409`: list again from the first page.

**Accepted credentials:** an organization-level Admin API key with the `read:claude_code_managed_settings` scope.

Every request must include the beta header `anthropic-beta: ce-claude-code-managed-settings-2026-10-06`. A request without it, or from an organization not enabled for this beta, returns `404`. The Claude Code Managed Settings API is in beta and is available to Claude Enterprise organizations only.

## Query parameters

- `limit: optional number`

  Number of items to return per page.

  Defaults to `20`. Ranges from `1` to `100`.

  minimum: 1, maximum: 100

- `page: optional string`

  Optionally set to the `next_page` token from the previous response.

## Headers

- `"anthropic-version": optional string`

  The version of the Claude API you want to use.

  Read more about versioning and our version history [here](https://platform.claude.com/docs/en/api/versioning?sdk=http).

- `"anthropic-beta": array of AnthropicBeta`

  This endpoint is in beta: requests must send `ce-claude-code-managed-settings-2026-10-06` in this header.

  - `string`

  - `"computer-use-2024-10-22"`

  - `"computer-use-2025-01-24"`

  - `"output-128k-2025-02-19"`

  - `"mcp-client-2025-04-04"`

  - `"mcp-client-2025-11-20"`

  - `"dev-full-thinking-2025-05-14"`

  - `"interleaved-thinking-2025-05-14"`

  - `"code-execution-2025-05-22"`

  - `"context-1m-2025-08-07"`

  - `"context-management-2025-06-27"`

  - `"model-context-window-exceeded-2025-08-26"`

  - `"fast-mode-2026-02-01"`

  - `"output-300k-2026-03-24"`

  - `"user-profiles-2026-03-24"`

  - `"user-profiles-2026-08-18"`

  - `"user-profiles-2026-09-04"`

  - `"advisor-tool-2026-03-01"`

  - `"managed-agents-2026-04-01"`

  - `"dreaming-2026-04-21"`

  - `"thinking-token-count-2026-05-13"`

  - `"server-side-fallback-2026-06-01"`

  - `"server-side-fallback-2026-07-01"`

  - `"fallback-credit-2026-06-01"`

  - `"fallback-credit-2026-07-01"`

  - `"agent-memory-2026-07-22"`

  - `"mid-conversation-tool-changes-2026-07-01"`

  - `"compact-2026-01-12"`

  - `"computer-use-2025-11-24"`

  - `"mcp-tunnels-2026-06-22"`

  - `"structured-outputs-2025-11-13"`

  - `"task-budgets-2026-03-13"`

  - `"thinking-display-updates-2026-08-18"`

  - `"mid-conversation-output-config-2026-07-01"`

  - `"thinking-binding-controls-2026-08-01"`

  - `"mid-conversation-system-clear-at-2026-08-21"`

  - `"compact-2026-09-04"`

  - `"inline-tools-2026-09-15"`

  - `"mcp-client-2026-09-15"`

  - `"ce-plugins-2026-09-01"`

  - `"spend-limit-reads-2026-09-26"`

  - `"telemetry-destinations-2026-08-11"`

  - `"webhooks-2026-10-07"`

  - `"admin-user-sign-out-2026-10-08"`

  - `"message-threads-2026-08-12"`

  - `"analytics-usage-cost-2026-08-24"`

  - `"experimental-claude-tag-2026-10-21"`

  - `"admin-ip-allowlist-2026-10-22"`

  - `"ce-claude-code-managed-settings-2026-10-06"`

  - `"ce-connectors-2026-09-16"`

  - `"ce-project-tags-2026-10-09"`

  - `"efs-2026-10-01"`

  - `"google-managed-data-controls-2026-09-01"`

  - `"mcp-client-2026-11-21"`

  - `"platform-efs-attestation-2026-11-05"`

  - `"resumption-2026-10-08"`

  - `"thinking-display-titles-2026-12-01"`

  - `"user-profiles-billing-2026-10-01"`

## Returns

- `data: array of BetaClaudeCodeRBACGroupManagedSettingsSummary`

  The RBAC Groups with settings on this page, highest precedence first.

  - `type: "claude_code_rbac_group_managed_settings_summary"`

    Always `claude_code_rbac_group_managed_settings_summary`.

    default: claude_code_rbac_group_managed_settings_summary

  - `created_at: string`

    When the settings document this group uses was first stored, in RFC 3339 format. This can be earlier than when the group got its settings, and it changes if the group gets a different document.

    format: date-time

  - `rbac_group_id: string`

    The RBAC Group's ID, prefixed `rbac_group_`.

  - `rbac_group_status: BetaClaudeCodeRBACGroupStatus`

    Whether the group is still one of the organization's RBAC Groups. Its `type` is `active` if it is, `deleted` if it is not, and `unknown` if that cannot be checked right now. A deleted group's settings stay in `rbac_group_order` but match no member.

    - `BetaClaudeCodeRBACGroupStatusActive object`

      - `type: "active"`

        Always `active`.

        default: active

    - `BetaClaudeCodeRBACGroupStatusDeleted object`

      - `type: "deleted"`

        Always `deleted`.

        default: deleted

    - `BetaClaudeCodeRBACGroupStatusUnknown object`

      - `type: "unknown"`

        Always `unknown`.

        default: unknown

  - `updated_at: string`

    When this group's settings or its position in the order last changed, in RFC 3339 format. Its position changes whenever the number of groups ahead of it changes.

    format: date-time

- `next_page: string or null`

  Token to provide in as `page` in the subsequent request to retrieve the next page of data.

## Example

```bash
curl https://api.anthropic.com/v1/organizations/claude_code/managed_settings/rbac_groups \
    -H 'anthropic-version: 2026-10-21' \
    -H 'anthropic-beta: ce-claude-code-managed-settings-2026-10-06' \
    -H "Authorization: Bearer $ANTHROPIC_API_KEY"
```

### Response (200)

```json
{
  "data": [
    {
      "created_at": "2019-12-27T18:11:19.117Z",
      "rbac_group_id": "rbac_group_012rppKaSVsmTo6NqRDXQXNF",
      "rbac_group_status": {
        "type": "active"
      },
      "type": "claude_code_rbac_group_managed_settings_summary",
      "updated_at": "2019-12-27T18:11:19.117Z"
    }
  ],
  "next_page": "next_page"
}
```