---
title: List RBAC Group Members
url: https://platform.claude.com/docs/en/api/beta/organization/rbac_groups/members/list
---

# List RBAC Group Members

**GET** `/v1/organizations/rbac_groups/{rbac_group_id}/members`

List members of an RBAC Group.

The RBAC Groups API is available to Claude Enterprise organizations only.

## Path parameters

- `rbac_group_id: string`

  ID of the RBAC Group.

## Query parameters

- `limit: optional number`

  Number of items to return per page.

  Defaults to `20`. Ranges from `1` to `1000`.

  default: 20, minimum: 1, maximum: 1000

- `page: optional string`

  Optionally set to the `next_page` token from the previous response.

## Headers

- `"anthropic-version": optional string`

  The version of the Claude API you want to use.

  Read more about versioning and our version history [here](https://platform.claude.com/docs/en/api/versioning?sdk=http).

## Returns

- `data: array of BetaRBACGroupMember`

  - `type: "rbac_group_member"`

    Object type.

    For RBAC Group Members, this is always `"rbac_group_member"`.

    default: rbac_group_member

  - `created_at: string`

    RFC 3339 timestamp of when the User was added to the RBAC Group.

    format: date-time

  - `email: string`

    Email of the User.

  - `rbac_group_id: string`

    ID of the RBAC Group.

  - `user_id: string`

    ID of the User.

- `has_more: boolean`

  Indicates if there are more results in the requested page direction.

- `next_page: string or null`

  Token to provide in as `page` in the subsequent request to retrieve the next page of data.

## Example

```bash
curl https://api.anthropic.com/v1/organizations/rbac_groups/$RBAC_GROUP_ID/members \
    -H 'anthropic-version: 2026-10-21' \
    -H "Authorization: Bearer $ANTHROPIC_API_KEY"
```

### Response (200)

```json
{
  "data": [
    {
      "created_at": "2024-10-30T23:58:27.427722Z",
      "email": "user@example.com",
      "rbac_group_id": "rbac_group_012rppKaSVsmTo6NqRDXQXNF",
      "type": "rbac_group_member",
      "user_id": "user_01WxYzAbCdEfGhJkMnPqRsTu"
    }
  ],
  "has_more": false,
  "next_page": "eyJjdXJzb3IiOiAicmJhY19ncm91cF8wMSJ9"
}
```