---
title: List RBAC Groups
url: https://platform.claude.com/docs/en/api/beta/organization/rbac_groups/list
---

# List RBAC Groups

**GET** `/v1/organizations/rbac_groups`

List RBAC Groups in the Claude Enterprise tenant.

The RBAC Groups API is available to Claude Enterprise organizations only.

## Query parameters

- `limit: optional number`

  Number of items to return per page.

  Defaults to `20`. Ranges from `1` to `1000`.

  default: 20, minimum: 1, maximum: 1000

- `page: optional string`

  Optionally set to the `next_page` token from the previous response.

## Headers

- `"anthropic-version": optional string`

  The version of the Claude API you want to use.

  Read more about versioning and our version history [here](https://platform.claude.com/docs/en/api/versioning?sdk=http).

## Returns

- `data: array of BetaRBACGroup`

  - `type: "rbac_group"`

    Object type.

    For RBAC Groups, this is always `"rbac_group"`.

    default: rbac_group

  - `id: string`

    ID of the RBAC Group.

  - `created_at: string`

    RFC 3339 timestamp of when the RBAC Group was created.

    format: date-time

  - `name: string`

    Name of the RBAC Group. Not uniqueness-enforced.

  - `role_ids: array of string or null`

    RBAC Role IDs attached to this RBAC Group. Role attachment is managed in the admin settings and is read-only on this API. `null` means role data was temporarily unavailable — retry to distinguish from an empty list.

  - `source_type: "direct" or "scim"`

    How the RBAC Group was created: `"direct"` for groups created directly (for example, in the organization's admin settings), `"scim"` for groups provisioned by the identity provider.

    - `"direct"`

    - `"scim"`

  - `updated_at: string`

    RFC 3339 timestamp of when the RBAC Group was last updated.

    format: date-time

- `has_more: boolean`

  Indicates if there are more results in the requested page direction.

- `next_page: string or null`

  Token to provide in as `page` in the subsequent request to retrieve the next page of data.

## Example

```bash
curl https://api.anthropic.com/v1/organizations/rbac_groups \
    -H 'anthropic-version: 2026-10-21' \
    -H "Authorization: Bearer $ANTHROPIC_API_KEY"
```

### Response (200)

```json
{
  "data": [
    {
      "id": "rbac_group_012rppKaSVsmTo6NqRDXQXNF",
      "created_at": "2024-10-30T23:58:27.427722Z",
      "name": "Engineering",
      "role_ids": [
        "rbac_role_016J8xVtKpDq3Wy9ZmN2hR4s"
      ],
      "source_type": "direct",
      "type": "rbac_group",
      "updated_at": "2024-10-30T23:58:27.427722Z"
    }
  ],
  "has_more": false,
  "next_page": "eyJjdXJzb3IiOiAicmJhY19ncm91cF8wMSJ9"
}
```