---
title: List RBAC Role Permissions
url: https://platform.claude.com/docs/en/api/beta/organization/rbac_roles/permissions/list
---

# List RBAC Role Permissions

**GET** `/v1/organizations/rbac_roles/{rbac_role_id}/permissions`

List the permissions an RBAC Role grants.

The RBAC Roles API is available to Claude Enterprise organizations only.

## Path parameters

- `rbac_role_id: string`

  ID of the RBAC Role.

## Query parameters

- `limit: optional number`

  Number of items to return per page.

  Defaults to `20`. Ranges from `1` to `1000`.

  default: 20, minimum: 1, maximum: 1000

- `page: optional string`

  Optionally set to the `next_page` token from the previous response.

## Headers

- `"anthropic-version": optional string`

  The version of the Claude API you want to use.

  Read more about versioning and our version history [here](https://platform.claude.com/docs/en/api/versioning?sdk=http).

## Returns

- `data: array of BetaRBACRolePermission`

  - `type: "rbac_role_permission"`

    Object type.

    For RBAC Role Permissions, this is always `"rbac_role_permission"`.

    default: rbac_role_permission

  - `action: string`

    Action the permission grants on the resource.

    The vocabulary follows the resource: an `organization` grant carries a
    product-feature entitlement (for example `chat`), an admin-panel
    permission entitlement (`permission_*`), or a blanket capability-access
    mode — `capability_access_all` grants every product-feature entitlement
    except `inference_hooks_inspection`, which a role holds only through its
    own row, and `capability_access_all_ga` grants the subset of those for
    stable features as it stands at permission-check time; neither mode grants
    model-access entitlements. A consumer enumerating a role's per-feature grants should
    treat a blanket row as granting every product-feature entitlement it
    covers, or it will under-report the role's effective access. A `connector_tool` grant carries
    a tool-access action (`use` or `always_allow`); a `connector_scope` grant
    carries the scope action `grant` (the role may receive the named OAuth
    scope when tokens are minted for the connector); `connector` and
    `all_connectors` grants carry a tool-access action, the scope action, or
    an authentication-method action (`interactive` or `managed`).

  - `resource: BetaRBACOrganizationPermissionResource or BetaRBACConnectorToolPermissionResource or BetaRBACConnectorScopePermissionResource or 2 more`

    What the permission applies to.

    A tagged union: `type` names the kind of resource and determines which
    identifier fields are present.

    - `BetaRBACOrganizationPermissionResource object`

      - `type: "organization"`

        Kind of resource the permission applies to.

        default: organization

      - `organization_id: string`

        UUID of the organization the permission applies to.

    - `BetaRBACConnectorToolPermissionResource object`

      - `type: "connector_tool"`

        Kind of resource the permission applies to.

        default: connector_tool

      - `connector_id: string`

        ID of the connector the permission applies to.

      - `tool_name: string`

        Published name of the connector tool the permission applies to.

        When the published name contains characters outside `[a-zA-Z0-9_-]` (or
        collides with a reserved form), it is server-encoded into a stable
        `{prefix}_{32-hex}` form — a shortened readable prefix of the name plus
        a hash — from which the published name is not recoverable.

    - `BetaRBACConnectorScopePermissionResource object`

      - `type: "connector_scope"`

        Kind of resource the permission applies to.

        default: connector_scope

      - `connector_id: string`

        ID of the connector the permission applies to.

      - `scope: string`

        OAuth scope the permission names — the role may receive this scope when
        tokens are minted for the connector.

        Subject to the same encoding rule as `tool_name`: a scope containing
        characters outside `[a-zA-Z0-9_-]` (or colliding with a reserved form)
        appears server-encoded in a stable `{prefix}_{32-hex}` form. OAuth
        scopes routinely contain `:` and `/`, so most appear encoded.

    - `BetaRBACConnectorPermissionResource object`

      - `type: "connector"`

        Kind of resource the permission applies to.

        default: connector

      - `connector_id: string`

        ID of the connector the permission applies to.

    - `BetaRBACAllConnectorsPermissionResource object`

      - `type: "all_connectors"`

        Kind of resource the permission applies to.

        default: all_connectors

- `has_more: boolean`

  Indicates whether there are more results beyond this page.

- `next_page: string or null`

  Opaque cursor for the next page. Pass as the `page` parameter on the next
  request.

## Errors

Any method can also return the general [HTTP errors](https://platform.claude.com/docs/en/api/errors?sdk=http).

Each code below is the value of `error.details.error_code` in the response body.

- `organization_type_not_supported` (HTTP status 400)

  The endpoint does not support the organization's type. Each endpoint's description says which organization types it supports.

- `parent_organization_required` (HTTP status 400)

  The endpoint serves only organizations that belong to a parent organization, and this organization belongs to none.

- `rbac_role_not_found` (HTTP status 404)

  No RBAC Role with this ID was found.

## Example

```bash
curl https://api.anthropic.com/v1/organizations/rbac_roles/$RBAC_ROLE_ID/permissions \
    -H 'anthropic-version: 2026-10-21' \
    -H "Authorization: Bearer $ANTHROPIC_API_KEY"
```

### Response (200)

```json
{
  "data": [
    {
      "action": "use",
      "resource": {
        "organization_id": "3c4f5e6d-7a8b-49c0-9d1e-2f3a4b5c6d7e",
        "type": "organization"
      },
      "type": "rbac_role_permission"
    }
  ],
  "has_more": true,
  "next_page": "eyJjdXJzb3IiOiAicmJhY19yb2xlXzAxIn0"
}
```