---
title: List RBAC Roles
url: https://platform.claude.com/docs/en/api/beta/organization/rbac_roles/list
---

# List RBAC Roles

**GET** `/v1/organizations/rbac_roles`

List RBAC Roles in the organization.

The RBAC Roles API is available to Claude Enterprise organizations only.

## Query parameters

- `limit: optional number`

  Number of items to return per page.

  Defaults to `20`. Ranges from `1` to `1000`.

  default: 20, minimum: 1, maximum: 1000

- `page: optional string`

  Optionally set to the `next_page` token from the previous response.

## Headers

- `"anthropic-version": optional string`

  The version of the Claude API you want to use.

  Read more about versioning and our version history [here](https://platform.claude.com/docs/en/api/versioning?sdk=http).

## Returns

- `data: array of BetaRBACRole`

  - `type: "rbac_role"`

    Object type.

    For RBAC Roles, this is always `"rbac_role"`.

    default: rbac_role

  - `id: string`

    ID of the RBAC Role.

  - `created_at: string`

    RFC 3339 datetime string indicating when the RBAC Role was created.

    format: date-time

  - `display_name: string`

    Name of the RBAC Role. For a built-in role, this is Anthropic's name for the access that the role grants. Anthropic may change this name, so to keep a lasting reference to a role, store its `id`.

  - `source: BetaRBACRoleSource`

    Whether the RBAC Role is built-in or custom. More values of `type` may be added, so do not treat every role that is not `built_in` as `custom`.

    - `BetaRBACRoleSourceBuiltIn object`

      - `type: "built_in"`

        Anthropic provisions the RBAC Role, and the organization's administrators cannot change or delete it.

        default: built_in

    - `BetaRBACRoleSourceCustom object`

      - `type: "custom"`

        The organization's administrators can change and delete the RBAC Role.

        default: custom

  - `updated_at: string`

    RFC 3339 datetime string indicating when the RBAC Role was last updated.

    format: date-time

- `has_more: boolean`

  Indicates whether there are more results beyond this page.

- `next_page: string or null`

  Opaque cursor for the next page. Pass as the `page` parameter on the next
  request.

## Errors

Any method can also return the general [HTTP errors](https://platform.claude.com/docs/en/api/errors?sdk=http).

Each code below is the value of `error.details.error_code` in the response body.

- `organization_type_not_supported` (HTTP status 400)

  The endpoint does not support the organization's type. Each endpoint's description says which organization types it supports.

- `parent_organization_required` (HTTP status 400)

  The endpoint serves only organizations that belong to a parent organization, and this organization belongs to none.

## Example

```bash
curl https://api.anthropic.com/v1/organizations/rbac_roles \
    -H 'anthropic-version: 2026-10-21' \
    -H "Authorization: Bearer $ANTHROPIC_API_KEY"
```

### Response (200)

```json
{
  "data": [
    {
      "id": "rbac_role_016J8xVtKpDq3Wy9ZmN2hR4s",
      "created_at": "2024-10-30T23:58:27.427722Z",
      "display_name": "Project Editor",
      "source": {
        "type": "built_in"
      },
      "type": "rbac_role",
      "updated_at": "2024-10-30T23:58:27.427722Z"
    }
  ],
  "has_more": true,
  "next_page": "eyJjdXJzb3IiOiAicmJhY19yb2xlXzAxIn0"
}
```