---
title: List Review Cases
url: https://platform.claude.com/docs/en/api/beta/compliance/review/cases/list
---

# List Review Cases

**GET** `/v1/compliance/review/cases`

List the review cases of every organization that the API key can reach, newest first by default. Both open and closed cases are returned unless `status` is set.

To sync, store the largest `updated_at` you have read, and send it as the at-or-after filter on `updated_at`, sorted by `updated_at` ascending. That finds new cases, newly closed cases, and cases with a new notice. Read every page, match results by `id`, and store the new largest value after the last page.

A request with the `anthropic-user-profile-id` header and no `user_profile_id` parameter returns a 400 error.

An Admin API key with the `read:compliance_review_cases` scope can call this endpoint.

## Query parameters

- `"created_at[gt]": optional string`

  Return only cases whose `created_at` is after this time.

  format: date-time

- `"created_at[gte]": optional string`

  Return only cases whose `created_at` is at or after this time.

  format: date-time

- `"created_at[lt]": optional string`

  Return only cases whose `created_at` is before this time.

  format: date-time

- `"created_at[lte]": optional string`

  Return only cases whose `created_at` is at or before this time.

  format: date-time

- `limit: optional number`

  Number of cases to return per page, between 1 and 100. Defaults to 20.

  format: int32

- `order: optional BetaComplianceReviewOrder`

  Sort direction, by `order_by` and then by `id`. Defaults to `desc`.

  - `"asc"`

    Oldest first.

  - `"desc"`

    Newest first.

- `order_by: optional BetaComplianceReviewCaseOrderBy`

  The field to sort by. Defaults to `created_at`.

  - `"created_at"`

    Sort by when Anthropic sent the case.

  - `"updated_at"`

    Sort by when the case last changed.

- `page: optional string`

  Opaque cursor from a previous response's `next_page`. Leave it out to get the first page. A cursor works only with the filters and sort order of the request that returned it.

- `status: optional BetaComplianceReviewCaseStatusFilter`

  Return only cases with this status. Leave it out to get both open and closed cases.

  - `"open"`

    Cases that Anthropic is waiting for a response to.

  - `"closed"`

    Cases that Anthropic has stopped waiting on.

- `"updated_at[gt]": optional string`

  Return only cases whose `updated_at` is after this time.

  format: date-time

- `"updated_at[gte]": optional string`

  Return cases whose `updated_at` is at or after this time. Cases slightly older than this time are also returned, so that a sync misses no change.

  format: date-time

- `"updated_at[lt]": optional string`

  Return only cases whose `updated_at` is before this time.

  format: date-time

- `"updated_at[lte]": optional string`

  Return only cases whose `updated_at` is at or before this time.

  format: date-time

- `user_profile_id: optional string`

  Return only cases where a message's `user_profile_id` is this ID, including cases that also have messages of other user profiles. A case stops matching once its messages' `user_profile_id` is null. An ID that matches no reachable case returns no cases. A request that sends the `anthropic-user-profile-id` header without this parameter returns a 400 error.

## Headers

- `"anthropic-version": optional string`

  The version of the Claude API you want to use.

  Read more about versioning and our version history [here](https://platform.claude.com/docs/en/api/versioning?sdk=http).

- `"anthropic-beta": optional array of AnthropicBeta`

  Optional header to specify the beta version(s) you want to use.

  - `string`

  - `"computer-use-2024-10-22"`

  - `"computer-use-2025-01-24"`

  - `"output-128k-2025-02-19"`

  - `"mcp-client-2025-04-04"`

  - `"mcp-client-2025-11-20"`

  - `"dev-full-thinking-2025-05-14"`

  - `"interleaved-thinking-2025-05-14"`

  - `"code-execution-2025-05-22"`

  - `"context-1m-2025-08-07"`

  - `"context-management-2025-06-27"`

  - `"model-context-window-exceeded-2025-08-26"`

  - `"fast-mode-2026-02-01"`

  - `"output-300k-2026-03-24"`

  - `"user-profiles-2026-03-24"`

  - `"user-profiles-2026-08-18"`

  - `"user-profiles-2026-09-04"`

  - `"advisor-tool-2026-03-01"`

  - `"managed-agents-2026-04-01"`

  - `"dreaming-2026-04-21"`

  - `"thinking-token-count-2026-05-13"`

  - `"server-side-fallback-2026-06-01"`

  - `"server-side-fallback-2026-07-01"`

  - `"fallback-credit-2026-06-01"`

  - `"fallback-credit-2026-07-01"`

  - `"agent-memory-2026-07-22"`

  - `"mid-conversation-tool-changes-2026-07-01"`

  - `"compact-2026-01-12"`

  - `"computer-use-2025-11-24"`

  - `"mcp-tunnels-2026-06-22"`

  - `"structured-outputs-2025-11-13"`

  - `"task-budgets-2026-03-13"`

  - `"thinking-display-updates-2026-08-18"`

  - `"mid-conversation-output-config-2026-07-01"`

  - `"thinking-binding-controls-2026-08-01"`

  - `"mid-conversation-system-clear-at-2026-08-21"`

  - `"compact-2026-09-04"`

  - `"inline-tools-2026-09-15"`

  - `"mcp-client-2026-09-15"`

  - `"ce-plugins-2026-09-01"`

  - `"spend-limit-reads-2026-09-26"`

  - `"telemetry-destinations-2026-08-11"`

  - `"webhooks-2026-10-07"`

  - `"admin-user-sign-out-2026-10-08"`

  - `"message-threads-2026-08-12"`

  - `"analytics-usage-cost-2026-08-24"`

  - `"experimental-claude-tag-2026-10-21"`

  - `"admin-ip-allowlist-2026-10-22"`

  - `"ce-claude-code-managed-settings-2026-10-06"`

  - `"ce-connectors-2026-09-16"`

  - `"ce-project-tags-2026-10-09"`

  - `"efs-2026-10-01"`

  - `"google-managed-data-controls-2026-09-01"`

  - `"mcp-client-2026-11-21"`

  - `"platform-efs-attestation-2026-11-05"`

  - `"resumption-2026-10-08"`

  - `"thinking-display-titles-2026-12-01"`

  - `"user-profiles-billing-2026-10-01"`

## Returns

- `data: array of BetaComplianceReviewCase`

  The cases on this page.

  - `type: "compliance_review_case"`

    The object type, always `compliance_review_case`.

  - `id: string`

    The unique ID of the case (`rvc_...`).

  - `created_at: string`

    When Anthropic sent the case. The time you have to respond starts here.

    format: date-time

  - `enforcement_actions: array of BetaComplianceReviewCaseAction`

    The enforcement actions that Anthropic recorded on the case, oldest first. Anthropic can add actions after sending the case. An action will stay in the list even if Anthropic lifts it.

    - `BetaComplianceReviewRefusalAction object`

      At least one listed message ended in a refusal.

      - `type: "refusal"`

    - `BetaComplianceReviewWarningLetterAction object`

      Anthropic emailed the organization a warning.

      - `type: "warning_letter"`

    - `BetaComplianceReviewOrganizationBannedAction object`

      Anthropic suspended the whole organization.

      - `type: "organization_banned"`

  - `organization_id: string`

    The UUID of the organization that sent the flagged messages, which the case belongs to.

  - `policy_categories: array of BetaComplianceReviewPolicyCategory`

    Anthropic's labels for why the messages were flagged, such as `cyber` or `fraud`. There is at least one. New values can appear, so accept a value that you don't know.

    - `"cyber"`

    - `"bio"`

    - `"chem"`

    - `"radnuc"`

    - `"cgw"`

    - `"mgw"`

    - `"io"`

    - `"fraud"`

    - `"violent_extremism"`

    - `"surveillance"`

    - `"human_exploitation"`

    - `"self_harm"`

    - `"adult_content"`

    - `"reasoning_extraction"`

    - `"frontier_llm"`

    - `"compromised_key"`

    - `"benign"`

    - `"other"`

    - `"undetermined"`

  - `status: BetaComplianceReviewCaseStatus`

    Whether Anthropic is still waiting for a response.

    - `BetaComplianceReviewCaseOpen object`

      Anthropic is waiting for a response to the case.

      - `type: "open"`

    - `BetaComplianceReviewCaseClosed object`

      Anthropic has stopped waiting for a response. A closed case stays closed.

      - `type: "closed"`

      - `reason: BetaComplianceReviewCaseCloseReason`

        Why the case closed. It doesn't change afterwards.

        - `type: "responded" or "window_ended" or "ended_by_anthropic"`

          `responded` means that Anthropic recorded a response. `window_ended` means that the time to respond ended with no response. `ended_by_anthropic` means that Anthropic ended the case before that time was over. New values can appear, so accept a value that you don't know.

          - `"responded"`

          - `"window_ended"`

          - `"ended_by_anthropic"`

  - `transcripts: array of BetaComplianceReviewTranscript`

    The flagged messages. There is at least one, and the list isn't paginated.

    - `item_id: string`

      The ID of the flagged message.

    - `user_profile_id: string or null`

      The ID of the user profile that the message belongs to. Null when the message belongs to none, or when the profile can no longer be looked up.

  - `updated_at: string`

    When the case last changed. It changes when Anthropic sends the case, when the case closes, and when Anthropic sends a notice about the case.

    format: date-time

  - `workspace_id: string or null`

    The ID of the workspace that sent the flagged messages (`wrkspc_...`). Null when the messages have no workspace, and it can be null for the default workspace.

  - `enforcement_action: BetaComplianceReviewEnforcementAction or null`

    **Deprecated**: Use `enforcement_actions` instead. It also lists warnings and bans.

    The case's refusal. Null when no refusal applied to the case. This field never has another type.

    - `BetaComplianceReviewRefusalAction object`

      At least one listed message ended in a refusal.

- `next_page: string or null`

  Cursor for the next page. Null on the last page. A page can be short or empty while this is set.

## Example

```bash
curl https://api.anthropic.com/v1/compliance/review/cases \
    -H 'anthropic-version: 2026-10-21' \
    -H "Authorization: Bearer $ANTHROPIC_API_KEY"
```

### Response (200)

```json
{
  "data": [
    {
      "id": "id",
      "created_at": "2019-12-27T18:11:19.117Z",
      "enforcement_action": {
        "type": "refusal"
      },
      "enforcement_actions": [
        {
          "type": "refusal"
        }
      ],
      "organization_id": "organization_id",
      "policy_categories": [
        "cyber"
      ],
      "status": {
        "type": "open"
      },
      "transcripts": [
        {
          "item_id": "item_id",
          "user_profile_id": "user_profile_id"
        }
      ],
      "type": "compliance_review_case",
      "updated_at": "2019-12-27T18:11:19.117Z",
      "workspace_id": "workspace_id"
    }
  ],
  "next_page": "next_page"
}
```

## Example (Claude Platform on AWS)

```bash
curl https://aws-external-anthropic.$AWS_REGION.api.aws/v1/compliance/review/cases \
    -H 'anthropic-version: 2026-10-21' \
    --aws-sigv4 "aws:amz:$AWS_REGION:aws-external-anthropic" \
    --user "$AWS_ACCESS_KEY_ID:$AWS_SECRET_ACCESS_KEY" \
    -H "x-amz-security-token: $AWS_SESSION_TOKEN" \
    -H "anthropic-workspace-id: $ANTHROPIC_AWS_WORKSPACE_ID"
```

## Example (Google Cloud, Anthropic managed)

```bash
curl https://claude.googleapis.com/v1/projects/$ANTHROPIC_GOOGLE_CLOUD_PROJECT/locations/global/claudeOrganization/invoke/v1/compliance/review/cases \
    -H 'anthropic-version: 2026-10-21' \
    -H "Authorization: Bearer $(gcloud auth application-default print-access-token)"
```