---
title: List Review Notices
url: https://platform.claude.com/docs/en/api/beta/compliance/review/notices/list
---

# List Review Notices

**GET** `/v1/compliance/review/notices`

List Anthropic's notices to the organizations that the API key can reach, newest first by default. A notice is returned only if the API key can read every case in its `case_ids`.

To poll, store the largest `created_at` you have read, and send it as the at-or-after filter on `created_at`. Read every page, match results by `id`, and store the new largest value after the last page.

An Admin API key with the `read:compliance_review_cases` scope can call this endpoint.

## Query parameters

- `case_id: optional string`

  Return only notices whose `case_ids` include this case (`rvc_...`). A case that the API key can't read returns an empty list.

- `"created_at[gt]": optional string`

  Return only notices whose `created_at` is after this time.

  format: date-time

- `"created_at[gte]": optional string`

  Return notices whose `created_at` is at or after this time. Notices slightly older than this time are also returned, so that a poll misses no notice.

  format: date-time

- `"created_at[lt]": optional string`

  Return only notices whose `created_at` is before this time.

  format: date-time

- `"created_at[lte]": optional string`

  Return only notices whose `created_at` is at or before this time.

  format: date-time

- `limit: optional number`

  Number of notices to return per page, between 1 and 100. Defaults to 20.

  format: int32

- `order: optional BetaComplianceReviewOrder`

  Sort direction, by `created_at` and then by `id`. Defaults to `desc`.

  - `"asc"`

    Oldest first.

  - `"desc"`

    Newest first.

- `page: optional string`

  Opaque cursor from a previous response's `next_page`. Leave it out to get the first page. A cursor works only with the filters and sort order of the request that returned it.

## Headers

- `"anthropic-version": optional string`

  The version of the Claude API you want to use.

  Read more about versioning and our version history [here](https://platform.claude.com/docs/en/api/versioning?sdk=http).

- `"anthropic-beta": optional array of AnthropicBeta`

  Optional header to specify the beta version(s) you want to use.

  - `string`

  - `"computer-use-2024-10-22"`

  - `"computer-use-2025-01-24"`

  - `"output-128k-2025-02-19"`

  - `"mcp-client-2025-04-04"`

  - `"mcp-client-2025-11-20"`

  - `"dev-full-thinking-2025-05-14"`

  - `"interleaved-thinking-2025-05-14"`

  - `"code-execution-2025-05-22"`

  - `"context-1m-2025-08-07"`

  - `"context-management-2025-06-27"`

  - `"model-context-window-exceeded-2025-08-26"`

  - `"fast-mode-2026-02-01"`

  - `"output-300k-2026-03-24"`

  - `"user-profiles-2026-03-24"`

  - `"user-profiles-2026-08-18"`

  - `"user-profiles-2026-09-04"`

  - `"advisor-tool-2026-03-01"`

  - `"managed-agents-2026-04-01"`

  - `"dreaming-2026-04-21"`

  - `"thinking-token-count-2026-05-13"`

  - `"server-side-fallback-2026-06-01"`

  - `"server-side-fallback-2026-07-01"`

  - `"fallback-credit-2026-06-01"`

  - `"fallback-credit-2026-07-01"`

  - `"agent-memory-2026-07-22"`

  - `"mid-conversation-tool-changes-2026-07-01"`

  - `"compact-2026-01-12"`

  - `"computer-use-2025-11-24"`

  - `"mcp-tunnels-2026-06-22"`

  - `"structured-outputs-2025-11-13"`

  - `"task-budgets-2026-03-13"`

  - `"thinking-display-updates-2026-08-18"`

  - `"mid-conversation-output-config-2026-07-01"`

  - `"thinking-binding-controls-2026-08-01"`

  - `"mid-conversation-system-clear-at-2026-08-21"`

  - `"compact-2026-09-04"`

  - `"inline-tools-2026-09-15"`

  - `"mcp-client-2026-09-15"`

  - `"ce-plugins-2026-09-01"`

  - `"spend-limit-reads-2026-09-26"`

  - `"telemetry-destinations-2026-08-11"`

  - `"webhooks-2026-10-07"`

  - `"admin-user-sign-out-2026-10-08"`

  - `"message-threads-2026-08-12"`

  - `"analytics-usage-cost-2026-08-24"`

  - `"experimental-claude-tag-2026-10-21"`

  - `"admin-ip-allowlist-2026-10-22"`

  - `"ce-claude-code-managed-settings-2026-10-06"`

  - `"ce-connectors-2026-09-16"`

  - `"ce-project-tags-2026-10-09"`

  - `"efs-2026-10-01"`

  - `"google-managed-data-controls-2026-09-01"`

  - `"mcp-client-2026-11-21"`

  - `"platform-efs-attestation-2026-11-05"`

  - `"resumption-2026-10-08"`

  - `"thinking-display-titles-2026-12-01"`

  - `"user-profiles-billing-2026-10-01"`

## Returns

- `data: array of BetaComplianceReviewNotice`

  The notices on this page.

  - `type: "compliance_review_notice"`

    The object type, always `compliance_review_notice`.

  - `id: string`

    The unique ID of the notice (`rvn_...`).

  - `case_ids: array of string`

    The IDs of the cases that the notice is about (`rvc_...`). Empty when the notice is about the whole organization.

  - `created_at: string`

    When Anthropic sent the notice.

    format: date-time

  - `kind: BetaComplianceReviewNoticeKind`

    What kind of notice this is.

    - `BetaComplianceReviewNoticeKindResponseRequested object`

      Anthropic asks you to respond to the cases in the notice's `case_ids`.

      - `type: "response_requested"`

    - `BetaComplianceReviewNoticeKindWarning object`

      Anthropic warns the organization. If the notice needs an answer, its `message` explains how to reply.

      - `type: "warning"`

    - `BetaComplianceReviewNoticeKindQuestion object`

      Anthropic asks the organization a question. The notice's `message` explains how to reply.

      - `type: "question"`

    - `BetaComplianceReviewNoticeKindActionTaken object`

      Anthropic took an action, such as a suspension. If the notice needs an answer, its `message` explains how to reply.

      - `type: "action_taken"`

      - `action: BetaComplianceReviewNoticeAction`

        The action that Anthropic took.

        - `BetaComplianceReviewWarningLetterAction object`

          Anthropic emailed the organization a warning.

          - `type: "warning_letter"`

        - `BetaComplianceReviewOrganizationBannedAction object`

          Anthropic suspended the whole organization.

          - `type: "organization_banned"`

        - `BetaComplianceReviewOtherAction object`

          Only the notice's `message` names the action.

          - `type: "other"`

  - `message: string`

    The text of the notice.

  - `organization_id: string`

    The UUID of the organization that the notice is for.

  - `respond_by: string or null`

    The time by which Anthropic asks for an answer. Null when there is no deadline. Missing it changes nothing on a case, and the time to respond to a case can end before it.

    format: date-time

- `next_page: string or null`

  Cursor for the next page. Null on the last page.

## Example

```bash
curl https://api.anthropic.com/v1/compliance/review/notices \
    -H 'anthropic-version: 2026-10-21' \
    -H "Authorization: Bearer $ANTHROPIC_API_KEY"
```

### Response (200)

```json
{
  "data": [
    {
      "id": "id",
      "case_ids": [
        "string"
      ],
      "created_at": "2019-12-27T18:11:19.117Z",
      "kind": {
        "type": "response_requested"
      },
      "message": "message",
      "organization_id": "organization_id",
      "respond_by": "2019-12-27T18:11:19.117Z",
      "type": "compliance_review_notice"
    }
  ],
  "next_page": "next_page"
}
```

## Example (Claude Platform on AWS)

```bash
curl https://aws-external-anthropic.$AWS_REGION.api.aws/v1/compliance/review/notices \
    -H 'anthropic-version: 2026-10-21' \
    --aws-sigv4 "aws:amz:$AWS_REGION:aws-external-anthropic" \
    --user "$AWS_ACCESS_KEY_ID:$AWS_SECRET_ACCESS_KEY" \
    -H "x-amz-security-token: $AWS_SESSION_TOKEN" \
    -H "anthropic-workspace-id: $ANTHROPIC_AWS_WORKSPACE_ID"
```

## Example (Google Cloud, Anthropic managed)

```bash
curl https://claude.googleapis.com/v1/projects/$ANTHROPIC_GOOGLE_CLOUD_PROJECT/locations/global/claudeOrganization/invoke/v1/compliance/review/notices \
    -H 'anthropic-version: 2026-10-21' \
    -H "Authorization: Bearer $(gcloud auth application-default print-access-token)"
```