---
title: List Service Account Workspace Members
url: https://platform.claude.com/docs/en/api/beta/organization/workspaces/service_accounts/list
---

# List Service Account Workspace Members

**GET** `/v1/organizations/workspaces/{workspace_id}/service_accounts`

**Requires an OAuth access token with the `org:admin` scope**, from `ant auth login --scope org:admin` or a workload identity federation rule; Admin API keys are not accepted. See [Manage WIF with the Admin API](https://platform.claude.com/docs/en/manage-claude/wif-admin-api?sdk=http).

List the service accounts that are members of a workspace.

Each entry includes the service account's `workspace_role`. Use `limit`
and the `next_page` cursor to paginate. Archived workspaces return 400;
use `GET /service_accounts/{id}/workspaces` to audit memberships of an
archived workspace. The implicit default-workspace membership is not
included in this list. Memberships of archived service accounts are
omitted from the results.

## Path parameters

- `workspace_id: string`

  ID of the workspace.

## Query parameters

- `limit: optional number`

  Number of results per page.

  default: 20, minimum: 1, maximum: 100

- `page: optional string`

  Opaque cursor from a previous response's `next_page`.

## Headers

- `"anthropic-version": optional string`

  The version of the Claude API you want to use.

  Read more about versioning and our version history [here](https://platform.claude.com/docs/en/api/versioning?sdk=http).

- `"anthropic-beta": optional array of AnthropicBeta`

  Optional header to specify the beta version(s) you want to use.

  - `string`

  - `"computer-use-2024-10-22"`

  - `"computer-use-2025-01-24"`

  - `"output-128k-2025-02-19"`

  - `"mcp-client-2025-04-04"`

  - `"mcp-client-2025-11-20"`

  - `"dev-full-thinking-2025-05-14"`

  - `"interleaved-thinking-2025-05-14"`

  - `"code-execution-2025-05-22"`

  - `"context-1m-2025-08-07"`

  - `"context-management-2025-06-27"`

  - `"model-context-window-exceeded-2025-08-26"`

  - `"fast-mode-2026-02-01"`

  - `"output-300k-2026-03-24"`

  - `"user-profiles-2026-03-24"`

  - `"user-profiles-2026-08-18"`

  - `"user-profiles-2026-09-04"`

  - `"advisor-tool-2026-03-01"`

  - `"managed-agents-2026-04-01"`

  - `"dreaming-2026-04-21"`

  - `"thinking-token-count-2026-05-13"`

  - `"server-side-fallback-2026-06-01"`

  - `"server-side-fallback-2026-07-01"`

  - `"fallback-credit-2026-06-01"`

  - `"fallback-credit-2026-07-01"`

  - `"agent-memory-2026-07-22"`

  - `"mid-conversation-tool-changes-2026-07-01"`

  - `"compact-2026-01-12"`

  - `"computer-use-2025-11-24"`

  - `"mcp-tunnels-2026-06-22"`

  - `"structured-outputs-2025-11-13"`

  - `"task-budgets-2026-03-13"`

  - `"thinking-display-updates-2026-08-18"`

  - `"mid-conversation-output-config-2026-07-01"`

  - `"thinking-binding-controls-2026-08-01"`

  - `"mid-conversation-system-clear-at-2026-08-21"`

  - `"compact-2026-09-04"`

  - `"inline-tools-2026-09-15"`

  - `"mcp-client-2026-09-15"`

  - `"ce-plugins-2026-09-01"`

  - `"spend-limit-reads-2026-09-26"`

  - `"telemetry-destinations-2026-08-11"`

  - `"webhooks-2026-10-07"`

  - `"admin-user-sign-out-2026-10-08"`

  - `"message-threads-2026-08-12"`

  - `"analytics-usage-cost-2026-08-24"`

  - `"experimental-claude-tag-2026-10-21"`

  - `"admin-ip-allowlist-2026-10-22"`

  - `"ce-claude-code-managed-settings-2026-10-06"`

  - `"ce-connectors-2026-09-16"`

  - `"ce-project-tags-2026-10-09"`

  - `"efs-2026-10-01"`

  - `"google-managed-data-controls-2026-09-01"`

  - `"mcp-client-2026-11-21"`

  - `"platform-efs-attestation-2026-11-05"`

  - `"resumption-2026-10-08"`

  - `"thinking-display-titles-2026-12-01"`

  - `"user-profiles-billing-2026-10-01"`

## Returns

- `data: array of BetaServiceAccountWorkspaceMember`

  - `type: "service_account_workspace_member"`

    default: service_account_workspace_member

  - `created_by_actor_id: string or null`

    Tagged ID (`user_...`/`svac_...`) of the actor who created this membership.

  - `implicit: boolean or null`

    True when this is the implicit default-workspace membership every service account has when no explicit membership exists. Implicit memberships have role `workspace_user` and cannot be removed.

  - `service_account_id: string`

    Tagged service account ID (`svac_...`).

  - `workspace_id: string`

    Tagged workspace ID (`wrkspc_...`).

  - `workspace_role: BetaWorkspaceRole`

    Role of the service account in this workspace. Service accounts cannot hold the `workspace_billing` role.

    - `"workspace_admin"`

    - `"workspace_billing"`

    - `"workspace_developer"`

    - `"workspace_restricted_developer"`

    - `"workspace_user"`

- `next_page: string or null`

  Opaque cursor for the next page, or null if no more results.

## Example

```bash
curl https://api.anthropic.com/v1/organizations/workspaces/$WORKSPACE_ID/service_accounts \
    -H 'anthropic-version: 2026-10-21' \
    -H "Authorization: Bearer $ANTHROPIC_API_KEY"
```

### Response (200)

```json
{
  "data": [
    {
      "created_by_actor_id": "created_by_actor_id",
      "implicit": true,
      "service_account_id": "service_account_id",
      "type": "service_account_workspace_member",
      "workspace_id": "workspace_id",
      "workspace_role": "workspace_admin"
    }
  ],
  "next_page": "next_page"
}
```