---
title: List Service Accounts
url: https://platform.claude.com/docs/en/api/beta/organization/service_accounts/list
---

# List Service Accounts

**GET** `/v1/organizations/service_accounts`

**Requires an OAuth access token with the `org:admin` scope**, from `ant auth login --scope org:admin` or a workload identity federation rule; Admin API keys are not accepted. See [Manage WIF with the Admin API](https://platform.claude.com/docs/en/manage-claude/wif-admin-api?sdk=http).

List service accounts in the caller's organization.

Results are ordered by creation time, newest first. Use `limit` and the
`next_page` cursor to paginate; set `include_archived=true` to include
archived service accounts.

## Query parameters

- `include_archived: optional boolean`

  Include archived resources. Defaults to false.

  default: false

- `limit: optional number`

  Number of results per page.

  default: 20, minimum: 1, maximum: 100

- `page: optional string`

  Opaque cursor from a previous response's `next_page`.

## Headers

- `"anthropic-version": optional string`

  The version of the Claude API you want to use.

  Read more about versioning and our version history [here](https://platform.claude.com/docs/en/api/versioning?sdk=http).

- `"anthropic-beta": optional array of AnthropicBeta`

  Optional header to specify the beta version(s) you want to use.

  - `string`

  - `"computer-use-2024-10-22"`

  - `"computer-use-2025-01-24"`

  - `"output-128k-2025-02-19"`

  - `"mcp-client-2025-04-04"`

  - `"mcp-client-2025-11-20"`

  - `"dev-full-thinking-2025-05-14"`

  - `"interleaved-thinking-2025-05-14"`

  - `"code-execution-2025-05-22"`

  - `"context-1m-2025-08-07"`

  - `"context-management-2025-06-27"`

  - `"model-context-window-exceeded-2025-08-26"`

  - `"fast-mode-2026-02-01"`

  - `"output-300k-2026-03-24"`

  - `"user-profiles-2026-03-24"`

  - `"user-profiles-2026-08-18"`

  - `"user-profiles-2026-09-04"`

  - `"advisor-tool-2026-03-01"`

  - `"managed-agents-2026-04-01"`

  - `"dreaming-2026-04-21"`

  - `"thinking-token-count-2026-05-13"`

  - `"server-side-fallback-2026-06-01"`

  - `"server-side-fallback-2026-07-01"`

  - `"fallback-credit-2026-06-01"`

  - `"fallback-credit-2026-07-01"`

  - `"agent-memory-2026-07-22"`

  - `"mid-conversation-tool-changes-2026-07-01"`

  - `"compact-2026-01-12"`

  - `"computer-use-2025-11-24"`

  - `"mcp-tunnels-2026-06-22"`

  - `"structured-outputs-2025-11-13"`

  - `"task-budgets-2026-03-13"`

  - `"thinking-display-updates-2026-08-18"`

  - `"mid-conversation-output-config-2026-07-01"`

  - `"thinking-binding-controls-2026-08-01"`

  - `"mid-conversation-system-clear-at-2026-08-21"`

  - `"compact-2026-09-04"`

  - `"inline-tools-2026-09-15"`

  - `"mcp-client-2026-09-15"`

  - `"ce-plugins-2026-09-01"`

  - `"spend-limit-reads-2026-09-26"`

  - `"telemetry-destinations-2026-08-11"`

  - `"webhooks-2026-10-07"`

  - `"admin-user-sign-out-2026-10-08"`

  - `"message-threads-2026-08-12"`

  - `"analytics-usage-cost-2026-08-24"`

  - `"experimental-claude-tag-2026-10-21"`

  - `"admin-ip-allowlist-2026-10-22"`

  - `"ce-claude-code-managed-settings-2026-10-06"`

  - `"ce-connectors-2026-09-16"`

  - `"ce-project-tags-2026-10-09"`

  - `"efs-2026-10-01"`

  - `"google-managed-data-controls-2026-09-01"`

  - `"mcp-client-2026-11-21"`

  - `"platform-efs-attestation-2026-11-05"`

  - `"resumption-2026-10-08"`

  - `"thinking-display-titles-2026-12-01"`

  - `"user-profiles-billing-2026-10-01"`

## Returns

- `data: array of BetaServiceAccount`

  - `type: "service_account"`

    default: service_account

  - `id: string`

    Tagged ID of the service account.

  - `archived_at: string or null`

    If set, this service account is archived.

    format: date-time

  - `archived_by_actor_id: string or null`

    Tagged ID (`user_`/`svac_`) of the actor that archived this service account.

  - `created_at: string`

    When this service account was created.

    format: date-time

  - `created_by_actor_id: string or null`

    Tagged ID (`user_`/`svac_`) of the actor that created this service account.

  - `description: string or null`

    Optional free-text description.

  - `name: string`

    Admin-chosen slug identifier.

  - `organization_role: "admin" or "developer"`

    Org-level role. A token with `org:admin` scope can do only what the service account's roles allow. Rules granting `org:admin` are managed in the Console.

    - `"admin"`

    - `"developer"`

  - `updated_at: string`

    When this service account was last updated.

    format: date-time

  - `updated_by_actor_id: string or null`

    Tagged ID (`user_`/`svac_`) of the actor that last updated this service account.

- `next_page: string or null`

  Opaque cursor for the next page, or null if no more results.

## Example

```bash
curl https://api.anthropic.com/v1/organizations/service_accounts \
    -H 'anthropic-version: 2026-10-21' \
    -H "Authorization: Bearer $ANTHROPIC_API_KEY"
```

### Response (200)

```json
{
  "data": [
    {
      "id": "svac_01SDCCSbTxrXDpWc1phhtcfK",
      "archived_at": "2019-12-27T18:11:19.117Z",
      "archived_by_actor_id": "archived_by_actor_id",
      "created_at": "2024-10-30T23:58:27.427722Z",
      "created_by_actor_id": "created_by_actor_id",
      "description": "description",
      "name": "ci-deploy-bot",
      "organization_role": "admin",
      "type": "service_account",
      "updated_at": "2024-10-30T23:58:27.427722Z",
      "updated_by_actor_id": "updated_by_actor_id"
    }
  ],
  "next_page": "next_page"
}
```