---
title: List Session Resources
url: https://platform.claude.com/docs/en/api/beta/sessions/resources/list
---

# List Session Resources

**GET** `/v1/sessions/{session_id}/resources`

List Session Resources

## Path parameters

- `session_id: string`

## Query parameters

- `limit: optional number`

  Maximum number of resources to return per page (max 1000). If omitted, returns all resources.

  format: int32, maximum: 1000

- `page: optional string`

  Opaque cursor from a previous response's `next_page` field.

## Headers

- `"anthropic-version": optional string`

  The version of the Claude API you want to use.

  Read more about versioning and our version history [here](https://platform.claude.com/docs/en/api/versioning?sdk=http).

- `"anthropic-beta": optional array of AnthropicBeta`

  This endpoint is in beta: requests must send `managed-agents-2026-04-01` in this header.

  - `string`

  - `"computer-use-2024-10-22"`

  - `"computer-use-2025-01-24"`

  - `"output-128k-2025-02-19"`

  - `"mcp-client-2025-04-04"`

  - `"mcp-client-2025-11-20"`

  - `"dev-full-thinking-2025-05-14"`

  - `"interleaved-thinking-2025-05-14"`

  - `"code-execution-2025-05-22"`

  - `"context-1m-2025-08-07"`

  - `"context-management-2025-06-27"`

  - `"model-context-window-exceeded-2025-08-26"`

  - `"fast-mode-2026-02-01"`

  - `"output-300k-2026-03-24"`

  - `"user-profiles-2026-03-24"`

  - `"user-profiles-2026-08-18"`

  - `"user-profiles-2026-09-04"`

  - `"advisor-tool-2026-03-01"`

  - `"managed-agents-2026-04-01"`

  - `"dreaming-2026-04-21"`

  - `"thinking-token-count-2026-05-13"`

  - `"server-side-fallback-2026-06-01"`

  - `"server-side-fallback-2026-07-01"`

  - `"fallback-credit-2026-06-01"`

  - `"fallback-credit-2026-07-01"`

  - `"agent-memory-2026-07-22"`

  - `"mid-conversation-tool-changes-2026-07-01"`

  - `"compact-2026-01-12"`

  - `"computer-use-2025-11-24"`

  - `"mcp-tunnels-2026-06-22"`

  - `"structured-outputs-2025-11-13"`

  - `"task-budgets-2026-03-13"`

  - `"thinking-display-updates-2026-08-18"`

  - `"mid-conversation-output-config-2026-07-01"`

  - `"thinking-binding-controls-2026-08-01"`

  - `"mid-conversation-system-clear-at-2026-08-21"`

  - `"compact-2026-09-04"`

  - `"inline-tools-2026-09-15"`

  - `"mcp-client-2026-09-15"`

  - `"ce-plugins-2026-09-01"`

  - `"spend-limit-reads-2026-09-26"`

  - `"telemetry-destinations-2026-08-11"`

  - `"webhooks-2026-10-07"`

  - `"admin-user-sign-out-2026-10-08"`

  - `"message-threads-2026-08-12"`

  - `"analytics-usage-cost-2026-08-24"`

  - `"experimental-claude-tag-2026-10-21"`

  - `"admin-ip-allowlist-2026-10-22"`

  - `"ce-claude-code-managed-settings-2026-10-06"`

  - `"ce-connectors-2026-09-16"`

  - `"ce-project-tags-2026-10-09"`

  - `"efs-2026-10-01"`

  - `"google-managed-data-controls-2026-09-01"`

  - `"mcp-client-2026-11-21"`

  - `"platform-efs-attestation-2026-11-05"`

  - `"resumption-2026-10-08"`

  - `"thinking-display-titles-2026-12-01"`

  - `"user-profiles-billing-2026-10-01"`

- `"anthropic-workspace-id": optional string`

  Optional header to select the Workspace for this request. The value is a Workspace ID (for example, `wrkspc_011CZkZaBF1tNoB5wlCeusgy`).

  Only needed for credentials that can act on more than one Workspace. A credential that belongs to a specific Workspace may omit it; if sent, it must match that Workspace.

## Returns

- `data: array of BetaManagedAgentsSessionResource`

  Resources for the session, ordered by `created_at`.

  - `BetaManagedAgentsGitHubRepositoryResource object`

    - `type: "github_repository"`

    - `id: string`

    - `created_at: string`

      A timestamp in RFC 3339 format

      format: date-time

    - `mount_path: string`

    - `updated_at: string`

      A timestamp in RFC 3339 format

      format: date-time

    - `url: string`

    - `checkout: optional BetaManagedAgentsBranchCheckout or BetaManagedAgentsCommitCheckout or null`

      - `BetaManagedAgentsBranchCheckout object`

        - `type: "branch"`

        - `name: string`

          Branch name to check out.

          minLength: 1, maxLength: 255

      - `BetaManagedAgentsCommitCheckout object`

        - `type: "commit"`

        - `sha: string`

          Full commit SHA to check out.

          minLength: 7, maxLength: 64, pattern: ^[0-9a-fA-F]+$

  - `BetaManagedAgentsFileResource object`

    - `type: "file"`

    - `id: string`

    - `created_at: string`

      A timestamp in RFC 3339 format

      format: date-time

    - `file_id: string`

    - `mount_path: string`

    - `updated_at: string`

      A timestamp in RFC 3339 format

      format: date-time

  - `BetaManagedAgentsMemoryStoreResource object`

    A memory store attached to an agent session.

    - `type: "memory_store"`

    - `memory_store_id: string`

      The memory store ID (memstore_...). Must belong to the caller's organization and workspace.

      pattern: ^memstore_[a-zA-Z0-9_]+$

    - `access: optional "read_write" or "read_only" or null`

      Access mode for the mounted store. Defaults to `read_write`. `read_only` mounts the store as a read-only filesystem.

      - `"read_write"`

      - `"read_only"`

    - `description: optional string`

      Description of the memory store, snapshotted at attach time. Rendered into the agent's system prompt. Empty string when the store has no description.

    - `instructions: optional string or null`

      Per-attachment guidance for the agent on how to use this store. Rendered into the memory section of the system prompt. Max 4096 chars.

      maxLength: 4096

    - `mount_path: optional string or null`

      Filesystem path where the store is mounted in the session container, e.g. /mnt/memory/user-preferences. Derived from the store's name. Output-only.

    - `name: optional string or null`

      Display name of the memory store, snapshotted at attach time. Later edits to the store's name do not propagate to this resource.

- `next_page: optional string or null`

  Opaque cursor for the next page. Null when no more results.

## Example

```bash
curl https://api.anthropic.com/v1/sessions/$SESSION_ID/resources \
    -H 'anthropic-version: 2026-10-21' \
    -H 'anthropic-beta: managed-agents-2026-04-01' \
    -H "Authorization: Bearer $ANTHROPIC_API_KEY"
```

### Response (200)

```json
{
  "data": [
    {
      "id": "sesrsc_011CZkZBJq5dWxk9fVLNcPht",
      "created_at": "2026-03-15T10:00:00Z",
      "file_id": "file_011CNha8iCJcU1wXNR6q4V8w",
      "mount_path": "/uploads/receipt.pdf",
      "type": "file",
      "updated_at": "2026-03-15T10:00:00Z"
    },
    {
      "id": "sesrsc_011CZkZCKr6eXym1gWMPdQiu",
      "created_at": "2026-03-15T10:00:00Z",
      "mount_path": "/workspace/example-repo",
      "type": "github_repository",
      "updated_at": "2026-03-15T10:00:00Z",
      "url": "https://github.com/example-org/example-repo",
      "checkout": {
        "name": "main",
        "type": "branch"
      }
    }
  ],
  "next_page": "page_MjAyNS0wNS0xNFQwMDowMDowMFo="
}
```

## Example (Claude Platform on AWS)

```bash
curl https://aws-external-anthropic.$AWS_REGION.api.aws/v1/sessions/$SESSION_ID/resources \
    -H 'anthropic-version: 2026-10-21' \
    -H 'anthropic-beta: managed-agents-2026-04-01' \
    --aws-sigv4 "aws:amz:$AWS_REGION:aws-external-anthropic" \
    --user "$AWS_ACCESS_KEY_ID:$AWS_SECRET_ACCESS_KEY" \
    -H "x-amz-security-token: $AWS_SESSION_TOKEN" \
    -H "anthropic-workspace-id: $ANTHROPIC_AWS_WORKSPACE_ID"
```

## Example (Google Cloud, Anthropic managed)

```bash
curl https://claude.googleapis.com/v1/projects/$ANTHROPIC_GOOGLE_CLOUD_PROJECT/locations/global/workspaces/$ANTHROPIC_GOOGLE_CLOUD_WORKSPACE_ID/invoke/v1/sessions/$SESSION_ID/resources \
    -H 'anthropic-version: 2026-10-21' \
    -H 'anthropic-beta: managed-agents-2026-04-01' \
    -H "Authorization: Bearer $(gcloud auth application-default print-access-token)"
```