---
title: List Session Thread Events (Amazon Bedrock)
url: https://platform.claude.com/docs/en/api/beta/bedrock/sessions/threads/events/list
---

# List Session Thread Events (Amazon Bedrock)

**GET** `/anthropic/v1/sessions/{session_id}/threads/{thread_id}/events`

Lists the thread's events. The result of a built-in tool call can be a `user.tool_result` event or an `agent.tool_result` event, so handle both.

## Path parameters

- `session_id: string`

  Unique identifier of the session the thread belongs to.

- `thread_id: string`

  Thread ID to list events for.

## Query parameters

- `limit: optional number`

  Maximum results per page. Default 1000, maximum 1000.

  format: int32, maximum: 1000

- `page: optional string`

  Opaque pagination cursor from a previous response's `next_page`. Forward-only.

## Headers

- `"anthropic-version": optional string`

  The version of the Claude API you want to use.

  Read more about versioning and our version history [here](https://platform.claude.com/docs/en/api/versioning?sdk=http).

- `"anthropic-beta": optional array of AnthropicBeta`

  This endpoint is in beta: requests must send `managed-agents-2026-04-01` in this header.

  - `string`

  - `"computer-use-2024-10-22"`

  - `"computer-use-2025-01-24"`

  - `"output-128k-2025-02-19"`

  - `"mcp-client-2025-04-04"`

  - `"mcp-client-2025-11-20"`

  - `"dev-full-thinking-2025-05-14"`

  - `"interleaved-thinking-2025-05-14"`

  - `"code-execution-2025-05-22"`

  - `"context-1m-2025-08-07"`

  - `"context-management-2025-06-27"`

  - `"model-context-window-exceeded-2025-08-26"`

  - `"fast-mode-2026-02-01"`

  - `"output-300k-2026-03-24"`

  - `"user-profiles-2026-03-24"`

  - `"user-profiles-2026-08-18"`

  - `"user-profiles-2026-09-04"`

  - `"advisor-tool-2026-03-01"`

  - `"managed-agents-2026-04-01"`

  - `"dreaming-2026-04-21"`

  - `"thinking-token-count-2026-05-13"`

  - `"server-side-fallback-2026-06-01"`

  - `"server-side-fallback-2026-07-01"`

  - `"fallback-credit-2026-06-01"`

  - `"fallback-credit-2026-07-01"`

  - `"agent-memory-2026-07-22"`

  - `"mid-conversation-tool-changes-2026-07-01"`

  - `"compact-2026-01-12"`

  - `"computer-use-2025-11-24"`

  - `"mcp-tunnels-2026-06-22"`

  - `"structured-outputs-2025-11-13"`

  - `"task-budgets-2026-03-13"`

  - `"thinking-display-updates-2026-08-18"`

  - `"mid-conversation-output-config-2026-07-01"`

  - `"thinking-binding-controls-2026-08-01"`

  - `"mid-conversation-system-clear-at-2026-08-21"`

  - `"compact-2026-09-04"`

  - `"inline-tools-2026-09-15"`

  - `"mcp-client-2026-09-15"`

  - `"ce-plugins-2026-09-01"`

  - `"spend-limit-reads-2026-09-26"`

  - `"telemetry-destinations-2026-08-11"`

  - `"webhooks-2026-10-07"`

  - `"admin-user-sign-out-2026-10-08"`

  - `"message-threads-2026-08-12"`

  - `"analytics-usage-cost-2026-08-24"`

  - `"experimental-claude-tag-2026-10-21"`

  - `"admin-ip-allowlist-2026-10-22"`

  - `"ce-claude-code-managed-settings-2026-10-06"`

  - `"ce-connectors-2026-09-16"`

  - `"ce-project-tags-2026-10-09"`

  - `"efs-2026-10-01"`

  - `"google-managed-data-controls-2026-09-01"`

  - `"mcp-client-2026-11-21"`

  - `"platform-efs-attestation-2026-11-05"`

  - `"resumption-2026-10-08"`

  - `"thinking-display-titles-2026-12-01"`

  - `"user-profiles-billing-2026-10-01"`

## Returns

- `data: array of BetaManagedAgentsBedrockSessionEvent`

  Events for the thread, ordered by `processed_at`.

  - `BetaManagedAgentsBedrockUserMessageEvent object`

    A user message event in the session conversation.

    - `type: "user.message"`

    - `id: string`

      Unique identifier for this event.

      pattern: ^sevt_(local_)?01[1-9A-HJ-NP-Za-km-z]{22}$

    - `content: array of BetaManagedAgentsTextBlock or BetaManagedAgentsImageBlock or BetaManagedAgentsDocumentBlock or BetaManagedAgentsRedactedBlock`

      Array of content blocks comprising the user message.

      - `BetaManagedAgentsTextBlock object`

        Regular text content.

        - `type: "text"`

        - `text: string`

          The text content.

          minLength: 1

      - `BetaManagedAgentsImageBlock object`

        Image content specified directly as base64 data or as a reference via a URL.

        - `type: "image"`

        - `source: BetaManagedAgentsBase64ImageSource or BetaManagedAgentsURLImageSource or BetaManagedAgentsFileImageSource`

          The source of the image data.

          - `BetaManagedAgentsBase64ImageSource object`

            Base64-encoded image data.

            - `type: "base64"`

            - `data: string`

              Base64-encoded image data.

              minLength: 1

            - `media_type: string`

              MIME type of the image (e.g., "image/png", "image/jpeg", "image/gif", "image/webp").

              minLength: 1

          - `BetaManagedAgentsURLImageSource object`

            Image referenced by URL.

            - `type: "url"`

            - `url: string`

              URL of the image to fetch.

              minLength: 1

          - `BetaManagedAgentsFileImageSource object`

            Image referenced by file ID.

            - `type: "file"`

            - `file_id: string`

              ID of a previously uploaded file.

              minLength: 1

      - `BetaManagedAgentsDocumentBlock object`

        Document content, either specified directly as base64 data, as text, or as a reference via a URL.

        - `type: "document"`

        - `source: BetaManagedAgentsBase64DocumentSource or BetaManagedAgentsPlainTextDocumentSource or BetaManagedAgentsURLDocumentSource or BetaManagedAgentsFileDocumentSource`

          The source of the document data.

          - `BetaManagedAgentsBase64DocumentSource object`

            Base64-encoded document data.

            - `type: "base64"`

            - `data: string`

              Base64-encoded document data.

              minLength: 1

            - `media_type: string`

              MIME type of the document (e.g., "application/pdf").

              minLength: 1

          - `BetaManagedAgentsPlainTextDocumentSource object`

            Plain text document content.

            - `type: "text"`

            - `data: string`

              The plain text content.

              minLength: 1

            - `media_type: "text/plain"`

              MIME type of the text content. Must be "text/plain".

          - `BetaManagedAgentsURLDocumentSource object`

            Document referenced by URL.

            - `type: "url"`

            - `url: string`

              URL of the document to fetch.

              minLength: 1

          - `BetaManagedAgentsFileDocumentSource object`

            Document referenced by file ID.

            - `type: "file"`

            - `file_id: string`

              ID of a previously uploaded file.

              minLength: 1

        - `context: optional string or null`

          Additional context about the document for the model.

        - `title: optional string or null`

          The title of the document.

      - `BetaManagedAgentsRedactedBlock object`

        Placeholder for content withheld by Anthropic model policy.

        - `type: "redacted"`

    - `sent_by: BetaManagedAgentsCallerIdentity or null`

      The caller that sent this event. Null when no sender was recorded.

      - `BetaManagedAgentsPersonActor object`

        A person who signed in through an identity provider.

        - `type: "person_actor"`

        - `issuer: string`

          The person's identity provider.

          maxLength: 512

        - `subject: string`

          The person's subject at that identity provider.

          maxLength: 1024

      - `BetaManagedAgentsRoleActor object`

        An IAM role.

        - `type: "role_actor"`

        - `arn: string`

          The IAM role's ARN.

          maxLength: 768

        - `role_id: string`

          The IAM role's unique ID.

          maxLength: 128

      - `BetaManagedAgentsIAMUserActor object`

        An IAM user.

        - `type: "iam_user_actor"`

        - `arn: string`

          The IAM user's ARN at the time of the request. Renaming the user changes its ARN and not its ID.

          maxLength: 768

        - `iam_user_id: string`

          The IAM user's unique ID.

          maxLength: 128

      - `BetaManagedAgentsRootUserActor object`

        The root user of an AWS account.

        - `type: "root_user_actor"`

        - `arn: string`

          The root user's ARN.

          maxLength: 768

    - `processed_at: optional string`

      Timestamp when the agent finished processing this message. Omitted while the event is queued.

      format: date-time

  - `BetaManagedAgentsBedrockUserInterruptEvent object`

    An interrupt event that pauses agent execution and returns control to the user.

    - `type: "user.interrupt"`

    - `id: string`

      Unique identifier for this event.

      pattern: ^sevt_(local_)?01[1-9A-HJ-NP-Za-km-z]{22}$

    - `sent_by: BetaManagedAgentsCallerIdentity or null`

      The caller that sent this event. Null when no sender was recorded.

    - `processed_at: optional string`

      Timestamp when the interrupt was processed. Omitted while the event is queued.

      format: date-time

    - `session_thread_id: optional string`

      If absent, interrupts every non-archived thread in a multiagent session (or the primary alone in a single-agent session). If present, interrupts only the named thread.

      pattern: ^sthr_(local_)?01[1-9A-HJ-NP-Za-km-z]{22}$

  - `BetaManagedAgentsBedrockUserToolConfirmationEvent object`

    A tool confirmation event that approves or denies a pending tool execution.

    - `type: "user.tool_confirmation"`

    - `id: string`

      Unique identifier for this event.

      pattern: ^sevt_(local_)?01[1-9A-HJ-NP-Za-km-z]{22}$

    - `result: "allow" or "deny"`

      The confirmation result: 'allow' or 'deny'.

      - `"allow"`

      - `"deny"`

    - `sent_by: BetaManagedAgentsCallerIdentity or null`

      The caller that sent this event. Null when no sender was recorded.

    - `tool_use_id: string`

      The id of the `agent.tool_use`, `agent.mcp_tool_use` or `agent.custom_tool_use` event this confirmation answers. That event has `evaluated_permission` `ask`. A `session.status_idle` event's `stop_reason.event_ids` field can also list the id, but that event can come much later, or never.

      pattern: ^(sevt_|toolu_)[A-Za-z0-9_-]+$

    - `deny_message: optional string`

      Message providing context for a 'deny' decision.

    - `processed_at: optional string`

      Timestamp when the confirmation was processed. Omitted while the event is queued.

      format: date-time

    - `session_thread_id: optional string`

      Set by the server to the subagent thread this confirmation was routed to. Omitted when it was routed to the primary thread.

      pattern: ^sthr_(local_)?01[1-9A-HJ-NP-Za-km-z]{22}$

  - `BetaManagedAgentsBedrockUserCustomToolResultEvent object`

    Event sent by the client providing the result of a custom tool execution.

    - `type: "user.custom_tool_result"`

    - `id: string`

      Unique identifier for this event.

      pattern: ^sevt_(local_)?01[1-9A-HJ-NP-Za-km-z]{22}$

    - `custom_tool_use_id: string`

      The id of the `agent.custom_tool_use` event this result corresponds to. A `session.status_idle` event's `stop_reason.event_ids` field can also list the id, but that event can come much later, or never.

    - `sent_by: BetaManagedAgentsCallerIdentity or null`

      The caller that sent this event. Null when no sender was recorded.

    - `content: optional array of BetaManagedAgentsTextBlock or BetaManagedAgentsImageBlock or BetaManagedAgentsDocumentBlock or BetaManagedAgentsSearchResultBlock`

      The result content returned by the tool.

      - `BetaManagedAgentsTextBlock object`

        Regular text content.

      - `BetaManagedAgentsImageBlock object`

        Image content specified directly as base64 data or as a reference via a URL.

      - `BetaManagedAgentsDocumentBlock object`

        Document content, either specified directly as base64 data, as text, or as a reference via a URL.

      - `BetaManagedAgentsSearchResultBlock object`

        A block containing a web search result.

        - `type: "search_result"`

        - `citations: BetaManagedAgentsSearchResultCitations`

          Citation settings for this search result.

          - `enabled: boolean`

            Whether citations are enabled for this search result.

        - `content: array of BetaManagedAgentsSearchResultContent`

          Array of text content blocks from the search result.

          - `type: "text"`

          - `text: string`

            The text content.

            minLength: 1

        - `source: string`

          The URL source of the search result.

          minLength: 1

        - `title: string`

          The title of the search result.

          minLength: 1

    - `is_error: optional boolean`

      Whether the tool execution resulted in an error.

    - `processed_at: optional string`

      Timestamp when this result was processed. Omitted while the event is queued.

      format: date-time

    - `session_thread_id: optional string`

      Set by the server to the subagent thread this result was routed to. Omitted when it was routed to the primary thread.

      pattern: ^sthr_(local_)?01[1-9A-HJ-NP-Za-km-z]{22}$

  - `BetaManagedAgentsBedrockUserDefineOutcomeEvent object`

    A stored `user.define_outcome` event. It holds the server-generated `outcome_id` that the `span.outcome_evaluation_*` events reference. Amazon Bedrock does not support outcomes: a request that sends this event fails with a 400 error. When the error has details, `error.details.error_code` is `feature_unsupported_on_platform`.

    - `type: "user.define_outcome"`

    - `id: string`

      Unique identifier for this event.

      pattern: ^sevt_(local_)?01[1-9A-HJ-NP-Za-km-z]{22}$

    - `description: string`

      What the agent should produce. Copied from the input event.

    - `max_iterations: number or null`

      Evaluate-then-revise cycles before giving up. Null when the input event set none.

      format: int32

    - `outcome_id: string`

      Server-generated `outc_` ID for this outcome. Referenced by `span.outcome_evaluation_*` events and the session's `outcome_evaluations` list.

      pattern: ^outc_(local_)?01[1-9A-HJ-NP-Za-km-z]{22}$

    - `processed_at: string`

      The arrival time while the outcome waits, then the time the server processed the event.

      format: date-time

    - `rubric: BetaManagedAgentsFileRubric or BetaManagedAgentsTextRubric`

      How to grade the outcome.

      - `BetaManagedAgentsFileRubric object`

        Rubric referenced by a file uploaded via the Files API.

        - `type: "file"`

        - `file_id: string`

          ID of the rubric file.

      - `BetaManagedAgentsTextRubric object`

        Rubric content provided inline as text.

        - `type: "text"`

        - `content: string`

          Rubric content. Plain text or markdown — the grader treats it as freeform text.

    - `sent_by: BetaManagedAgentsCallerIdentity or null`

      The caller that sent this event. Null when no sender was recorded.

  - `BetaManagedAgentsUserToolResultEvent object`

    Event sent by the client providing the result of an agent-toolset tool execution. Only valid on `self_hosted` environments, where sandbox-routed tools are executed by the client rather than the server.

    - `type: "user.tool_result"`

    - `id: string`

      Unique identifier for this event.

    - `tool_use_id: string`

      The id of the `agent.tool_use` event this result corresponds to, which can be found in the last `session.status_idle` [event's](https://platform.claude.com/docs/en/api/beta/sessions/events/list?sdk=http#beta_managed_agents_session_requires_action.event_ids) `stop_reason.event_ids` field. If the session has `async_tools` enabled, the session may never enter the idle state, so watch for `agent.tool_use` events and not session status. Run a call only if its `evaluated_permission` is `allow`, or after a `user.tool_confirmation` allows it.

    - `content: optional array of BetaManagedAgentsTextBlock or BetaManagedAgentsImageBlock or BetaManagedAgentsDocumentBlock or BetaManagedAgentsSearchResultBlock`

      The result content returned by the tool.

      - `BetaManagedAgentsTextBlock object`

        Regular text content.

      - `BetaManagedAgentsImageBlock object`

        Image content specified directly as base64 data or as a reference via a URL.

      - `BetaManagedAgentsDocumentBlock object`

        Document content, either specified directly as base64 data, as text, or as a reference via a URL.

      - `BetaManagedAgentsSearchResultBlock object`

        A block containing a web search result.

    - `is_error: optional boolean or null`

      Whether the tool execution resulted in an error.

    - `processed_at: optional string or null`

      Timestamp when this result was processed.

      format: date-time

    - `session_thread_id: optional string or null`

      Set by the server to the subagent thread this result was routed to. Omitted when it was routed to the primary thread.

  - `BetaManagedAgentsBedrockSystemMessageEvent object`

    A mid-conversation system message event. Carries system-role content that is appended to the session as a `role: "system"` turn.

    - `type: "system.message"`

    - `id: string`

      Unique identifier for this event.

      pattern: ^sevt_(local_)?01[1-9A-HJ-NP-Za-km-z]{22}$

    - `content: array of BetaManagedAgentsSystemContentBlock`

      System content blocks. Text-only.

      - `type: "text"`

      - `text: string`

        The text content.

        minLength: 1

    - `sent_by: BetaManagedAgentsCallerIdentity or null`

      The caller that sent this event. Null when no sender was recorded.

    - `processed_at: optional string`

      Timestamp when this system message was processed. Omitted while the event is queued.

      format: date-time

  - `BetaManagedAgentsAgentCustomToolUseEvent object`

    Event emitted when the agent calls a custom tool. When `evaluated_permission` is present, act on it as soon as this event arrives, without waiting for `session.status_idle`: on `allow`, run the tool and send `user.custom_tool_result`; on `ask`, send `user.tool_confirmation`; on `deny`, do not run the tool. The session stays `running` while it has other work to do, so an idle event for this call can come much later, or never. When `evaluated_permission` is absent, no decision is shown and the server may have refused the call: run it only once a `session.status_idle` lists its id in `stop_reason.event_ids`, even if that takes a long time or never happens. In either case, the server can close a call before the client answers it, for example at an interrupt: a result for this event's id that the client did not send then appears on the thread that made the call. The call is then over: do not start the tool, stop it if it is running, and send nothing more for this id.

    - `type: "agent.custom_tool_use"`

    - `id: string`

      Unique identifier for this event.

    - `input: map[unknown]`

      Input parameters for the tool call.

    - `name: string`

      Name of the custom tool being called.

    - `processed_at: string`

      Timestamp when this tool use was processed.

      format: date-time

    - `evaluated_permission: optional BetaManagedAgentsAgentEvaluatedPermission`

      The server's permission decision for this call. allow: the call waits for the client to run the tool and send `user.custom_tool_result`. ask: the call waits for a `user.tool_confirmation` naming this event's id; if the client allows the call, it then runs the tool and sends `user.custom_tool_result` for the same id, and no new `agent.custom_tool_use` event comes for it. deny: the call is not for the client to run; the server closes it with an error result itself, and any result the client sends for this id has no effect. Can be absent, for example on events recorded before custom tools carried a permission policy. An absent value is not a decision, and the server may have refused the call: run such a call only once a `session.status_idle` lists its id in `stop_reason.event_ids`. If `evaluated_permission` is present, do not wait for an idle event.

      - `"allow"`

      - `"ask"`

      - `"deny"`

    - `evaluation: optional BetaManagedAgentsAgentToolEvaluation`

      Which resolved permission_policy produced evaluated_permission: always_allow, always_ask, or auto (with the server's per-invocation judgement). Absent when evaluated_permission is absent, and when the server refused the call before any policy applied (for example, the tool was removed from the session); such a refusal has evaluated_permission deny.

      - `BetaManagedAgentsAgentToolEvaluationAlwaysAllow object`

        The resolved permission_policy was always_allow; accompanies evaluated_permission "allow".

        - `type: "always_allow"`

      - `BetaManagedAgentsAgentToolEvaluationAlwaysAsk object`

        The resolved permission_policy was always_ask; accompanies evaluated_permission "ask".

        - `type: "always_ask"`

      - `BetaManagedAgentsAgentToolEvaluationAuto object`

        The resolved permission_policy was auto: the server judged this invocation individually.

        - `type: "auto"`

        - `evaluated_permission: BetaManagedAgentsAgentAutoEvaluatedPermission`

          The server's judgement for this invocation.

          - `BetaManagedAgentsAgentAutoEvaluatedPermissionAllow object`

            The server judged the invocation safe to execute without client approval.

            - `type: "allow"`

          - `BetaManagedAgentsAgentAutoEvaluatedPermissionAsk object`

            The server reached no judgement; the invocation is held for client approval.

            - `type: "ask"`

            - `reason_code: string`

              The judgement's grounds in registry-bound terms, for client branching and audit rather than end-user display. Open registry; currently "indeterminate" (no judgement was reached). Clients must tolerate values outside this set.

              maxLength: 64

          - `BetaManagedAgentsAgentAutoEvaluatedPermissionDeny object`

            The server judged the invocation high-risk, or reached no judgement and did not hold it for client approval (for example, because the organization is out of credits or has reached a spend limit): it is not executed, and an error tool result is appended in its place.

            - `type: "deny"`

            - `reason_code: string`

              The judgement's grounds in registry-bound terms. Open registry; currently "high_risk" (judged high-risk; the call does not run) and "indeterminate" (no judgement was reached; the call does not run). Clients must tolerate values outside this set.

              maxLength: 64

    - `session_thread_id: optional string or null`

      When set, this event was cross-posted from a subagent's thread to surface its custom tool use on the primary thread's stream. Empty on the thread's own events. Informational only: the server routes the matching `user.custom_tool_result` by `custom_tool_use_id`, so clients do not send it back.

  - `BetaManagedAgentsAgentMessageEvent object`

    An agent response event in the session conversation.

    - `type: "agent.message"`

    - `id: string`

      Unique identifier for this event.

    - `content: array of BetaManagedAgentsTextBlock or BetaManagedAgentsRedactedBlock`

      Array of text blocks comprising the agent response.

      - `BetaManagedAgentsTextBlock object`

        Regular text content.

      - `BetaManagedAgentsRedactedBlock object`

        Placeholder for content withheld by Anthropic model policy.

    - `processed_at: string`

      Timestamp when this response was generated.

      format: date-time

  - `BetaManagedAgentsAgentThinkingEvent object`

    Indicates the agent is making forward progress via extended thinking. A progress signal, not a content carrier.

    - `type: "agent.thinking"`

    - `id: string`

      Unique identifier for this event.

    - `processed_at: string`

      Timestamp when this thinking was produced.

      format: date-time

  - `BetaManagedAgentsAgentMCPToolUseEvent object`

    Event emitted when the agent invokes a tool provided by an MCP server.

    - `type: "agent.mcp_tool_use"`

    - `id: string`

      Unique identifier for this event.

    - `input: map[unknown]`

      Input parameters for the tool call.

    - `mcp_server_name: string`

      Name of the MCP server providing the tool.

    - `name: string`

      Name of the MCP tool being used.

    - `processed_at: string`

      Timestamp when this event was processed.

      format: date-time

    - `evaluated_permission: optional BetaManagedAgentsAgentEvaluatedPermission`

      The evaluated permission policy for this tool invocation.

    - `evaluation: optional BetaManagedAgentsAgentToolEvaluation`

      Which resolved permission_policy produced evaluated_permission: always_allow, always_ask, or auto (with the server's per-invocation judgement). Absent only when the server refused the call before any policy applied (for example, the named tool is not enabled in the session); such a refusal has evaluated_permission deny. An event recorded before this field existed reads as the arm its evaluated_permission implies (always_allow for allow, always_ask for ask).

    - `session_thread_id: optional string or null`

      When set, this event was cross-posted from a subagent's thread to surface its permission request on the primary thread's stream. Empty on the thread's own events. Informational only: the server routes the matching `user.tool_confirmation` by `tool_use_id`, so clients do not send it back.

  - `BetaManagedAgentsBedrockAgentMCPToolResultEvent object`

    Event representing the result of an MCP tool execution.

    - `type: "agent.mcp_tool_result"`

    - `id: string`

      Unique identifier for this event.

      pattern: ^sevt_(local_)?01[1-9A-HJ-NP-Za-km-z]{22}$

    - `content: array of BetaManagedAgentsTextBlock or BetaManagedAgentsImageBlock or BetaManagedAgentsDocumentBlock or BetaManagedAgentsSearchResultBlock`

      The result content returned by the tool.

      - `BetaManagedAgentsTextBlock object`

        Regular text content.

      - `BetaManagedAgentsImageBlock object`

        Image content specified directly as base64 data or as a reference via a URL.

      - `BetaManagedAgentsDocumentBlock object`

        Document content, either specified directly as base64 data, as text, or as a reference via a URL.

      - `BetaManagedAgentsSearchResultBlock object`

        A block containing a web search result.

    - `is_error: boolean`

      Whether the tool execution resulted in an error.

    - `mcp_tool_use_id: string`

      The id of the `agent.mcp_tool_use` event this result corresponds to.

      pattern: ^sevt_(local_)?01[1-9A-HJ-NP-Za-km-z]{22}$

    - `processed_at: string or null`

      Timestamp when this event was processed. Null while the result is queued.

      format: date-time

  - `BetaManagedAgentsAgentToolUseEvent object`

    Event emitted when the agent invokes a built-in agent tool.

    - `type: "agent.tool_use"`

    - `id: string`

      Unique identifier for this event.

    - `input: map[unknown]`

      Input parameters for the tool call.

    - `name: string`

      Name of the agent tool being used.

    - `processed_at: string`

      Timestamp when this event was processed.

      format: date-time

    - `evaluated_permission: optional BetaManagedAgentsAgentEvaluatedPermission`

      The evaluated permission policy for this tool invocation.

    - `evaluation: optional BetaManagedAgentsAgentToolEvaluation`

      Which resolved permission_policy produced evaluated_permission: always_allow, always_ask, or auto (with the server's per-invocation judgement). Absent only when the server refused the call before any policy applied (for example, the named tool is not enabled in the session); such a refusal has evaluated_permission deny. An event recorded before this field existed reads as the arm its evaluated_permission implies (always_allow for allow, always_ask for ask).

    - `session_thread_id: optional string or null`

      When set, this event was cross-posted from a subagent's thread to surface its permission request on the primary thread's stream. Empty on the thread's own events. Informational only: the server routes the matching `user.tool_confirmation` or `user.tool_result` by `tool_use_id`, so clients do not send it back.

  - `BetaManagedAgentsBedrockAgentToolResultEvent object`

    The result of a tool call that the service ran or ended itself, such as a memory tool call, or a built-in tool call that was interrupted or denied. A call that goes to the sandbox normally gets a `user.tool_result` event instead, even when the sandbox does not start or stops answering. Clients cannot send either event.

    - `type: "agent.tool_result"`

    - `id: string`

      Unique identifier for this event.

      pattern: ^sevt_(local_)?01[1-9A-HJ-NP-Za-km-z]{22}$

    - `content: array of BetaManagedAgentsTextBlock or BetaManagedAgentsImageBlock or BetaManagedAgentsDocumentBlock or BetaManagedAgentsSearchResultBlock`

      The result content returned by the tool.

      - `BetaManagedAgentsTextBlock object`

        Regular text content.

      - `BetaManagedAgentsImageBlock object`

        Image content specified directly as base64 data or as a reference via a URL.

      - `BetaManagedAgentsDocumentBlock object`

        Document content, either specified directly as base64 data, as text, or as a reference via a URL.

      - `BetaManagedAgentsSearchResultBlock object`

        A block containing a web search result.

    - `is_error: boolean`

      Whether the tool execution resulted in an error.

    - `processed_at: string or null`

      Timestamp when this event was processed. Null while the result is queued.

      format: date-time

    - `tool_use_id: string`

      The id of the `agent.tool_use` event this result corresponds to.

      pattern: ^sevt_(local_)?01[1-9A-HJ-NP-Za-km-z]{22}$

  - `BetaManagedAgentsAgentThreadMessageReceivedEvent object`

    Delivery event written to the target thread's input stream when an agent-to-agent message arrives.

    - `type: "agent.thread_message_received"`

    - `id: string`

      Unique identifier for this event.

    - `content: array of BetaManagedAgentsTextBlock or BetaManagedAgentsImageBlock or BetaManagedAgentsDocumentBlock or BetaManagedAgentsRedactedBlock`

      Message content blocks.

      - `BetaManagedAgentsTextBlock object`

        Regular text content.

      - `BetaManagedAgentsImageBlock object`

        Image content specified directly as base64 data or as a reference via a URL.

      - `BetaManagedAgentsDocumentBlock object`

        Document content, either specified directly as base64 data, as text, or as a reference via a URL.

      - `BetaManagedAgentsRedactedBlock object`

        Placeholder for content withheld by Anthropic model policy.

    - `from_session_thread_id: string`

      Public `sthr_` ID of the thread that sent the message.

    - `processed_at: string`

      Timestamp when the message was received.

      format: date-time

    - `from_agent_name: optional string or null`

      Name of the callable agent this message came from. Absent when received from the primary agent.

  - `BetaManagedAgentsAgentThreadMessageSentEvent object`

    Observability event emitted to the sender's output stream when an agent-to-agent message is sent.

    - `type: "agent.thread_message_sent"`

    - `id: string`

      Unique identifier for this event.

    - `content: array of BetaManagedAgentsTextBlock or BetaManagedAgentsImageBlock or BetaManagedAgentsDocumentBlock or BetaManagedAgentsRedactedBlock`

      Message content blocks.

      - `BetaManagedAgentsTextBlock object`

        Regular text content.

      - `BetaManagedAgentsImageBlock object`

        Image content specified directly as base64 data or as a reference via a URL.

      - `BetaManagedAgentsDocumentBlock object`

        Document content, either specified directly as base64 data, as text, or as a reference via a URL.

      - `BetaManagedAgentsRedactedBlock object`

        Placeholder for content withheld by Anthropic model policy.

    - `processed_at: string`

      Timestamp when the message was sent.

      format: date-time

    - `to_session_thread_id: string`

      Public `sthr_` ID of the thread the message was sent to.

    - `to_agent_name: optional string or null`

      Name of the callable agent this message was sent to. Absent when sent to the primary agent.

  - `BetaManagedAgentsAgentThreadContextCompactedEvent object`

    Indicates that context compaction (summarization) occurred during the session.

    - `type: "agent.thread_context_compacted"`

    - `id: string`

      Unique identifier for this event.

    - `processed_at: string`

      Timestamp when compaction was processed.

      format: date-time

  - `BetaManagedAgentsBedrockSessionErrorEvent object`

    An error event indicating a problem occurred during session execution.

    - `type: "session.error"`

    - `id: string`

      Unique identifier for this event.

      pattern: ^sevt_(local_)?01[1-9A-HJ-NP-Za-km-z]{22}$

    - `error: BetaManagedAgentsUnknownErrorObject or BetaManagedAgentsModelOverloadedErrorObject or BetaManagedAgentsModelRateLimitedErrorObject or 11 more`

      - `BetaManagedAgentsUnknownErrorObject object`

        An unknown or unexpected error occurred during session execution. A fallback variant; clients that don't recognize a new error code can match on `retry_status` and `message` alone.

        - `type: "unknown_error"`

        - `message: string`

          Human-readable error description.

        - `retry_status: BetaManagedAgentsRetryStatusRetrying or BetaManagedAgentsRetryStatusExhausted or BetaManagedAgentsRetryStatusTerminal`

          What the client should do next.

          - `BetaManagedAgentsRetryStatusRetrying object`

            The server is retrying automatically. Client should wait; the same error type may fire again as retrying, then once as exhausted when the retry budget runs out.

            - `type: "retrying"`

          - `BetaManagedAgentsRetryStatusExhausted object`

            This turn is dead and the session returns to idle. Client may send a new prompt. User messages that the agent has not yet read stay queued for a later turn. If the session has `async_tools` enabled, it can stay `running` with no time limit. The client can send a new prompt before it goes idle, which can end open tool calls. It can also go idle with `requires_action` if a tool call still waits on the client.

            - `type: "exhausted"`

          - `BetaManagedAgentsRetryStatusTerminal object`

            The session encountered a terminal error and will transition to `terminated` state.

            - `type: "terminal"`

      - `BetaManagedAgentsModelOverloadedErrorObject object`

        The model is currently overloaded. Emitted after automatic retries are exhausted.

        - `type: "model_overloaded_error"`

        - `message: string`

          Human-readable error description.

        - `retry_status: BetaManagedAgentsRetryStatusRetrying or BetaManagedAgentsRetryStatusExhausted or BetaManagedAgentsRetryStatusTerminal`

          What the client should do next.

          - `BetaManagedAgentsRetryStatusRetrying object`

            The server is retrying automatically. Client should wait; the same error type may fire again as retrying, then once as exhausted when the retry budget runs out.

          - `BetaManagedAgentsRetryStatusExhausted object`

            This turn is dead and the session returns to idle. Client may send a new prompt. User messages that the agent has not yet read stay queued for a later turn. If the session has `async_tools` enabled, it can stay `running` with no time limit. The client can send a new prompt before it goes idle, which can end open tool calls. It can also go idle with `requires_action` if a tool call still waits on the client.

          - `BetaManagedAgentsRetryStatusTerminal object`

            The session encountered a terminal error and will transition to `terminated` state.

      - `BetaManagedAgentsModelRateLimitedErrorObject object`

        The model request was rate-limited.

        - `type: "model_rate_limited_error"`

        - `message: string`

          Human-readable error description.

        - `retry_status: BetaManagedAgentsRetryStatusRetrying or BetaManagedAgentsRetryStatusExhausted or BetaManagedAgentsRetryStatusTerminal`

          What the client should do next.

          - `BetaManagedAgentsRetryStatusRetrying object`

            The server is retrying automatically. Client should wait; the same error type may fire again as retrying, then once as exhausted when the retry budget runs out.

          - `BetaManagedAgentsRetryStatusExhausted object`

            This turn is dead and the session returns to idle. Client may send a new prompt. User messages that the agent has not yet read stay queued for a later turn. If the session has `async_tools` enabled, it can stay `running` with no time limit. The client can send a new prompt before it goes idle, which can end open tool calls. It can also go idle with `requires_action` if a tool call still waits on the client.

          - `BetaManagedAgentsRetryStatusTerminal object`

            The session encountered a terminal error and will transition to `terminated` state.

      - `BetaManagedAgentsModelRequestFailedErrorObject object`

        A model request failed for a reason other than overload or rate-limiting.

        - `type: "model_request_failed_error"`

        - `message: string`

          Human-readable error description.

        - `retry_status: BetaManagedAgentsRetryStatusRetrying or BetaManagedAgentsRetryStatusExhausted or BetaManagedAgentsRetryStatusTerminal`

          What the client should do next.

          - `BetaManagedAgentsRetryStatusRetrying object`

            The server is retrying automatically. Client should wait; the same error type may fire again as retrying, then once as exhausted when the retry budget runs out.

          - `BetaManagedAgentsRetryStatusExhausted object`

            This turn is dead and the session returns to idle. Client may send a new prompt. User messages that the agent has not yet read stay queued for a later turn. If the session has `async_tools` enabled, it can stay `running` with no time limit. The client can send a new prompt before it goes idle, which can end open tool calls. It can also go idle with `requires_action` if a tool call still waits on the client.

          - `BetaManagedAgentsRetryStatusTerminal object`

            The session encountered a terminal error and will transition to `terminated` state.

      - `BetaManagedAgentsMCPConnectionFailedErrorObject object`

        Failed to connect to an MCP server.

        - `type: "mcp_connection_failed_error"`

        - `mcp_server_name: string`

          Name of the MCP server that failed to connect.

        - `message: string`

          Human-readable error description.

        - `retry_status: BetaManagedAgentsRetryStatusRetrying or BetaManagedAgentsRetryStatusExhausted or BetaManagedAgentsRetryStatusTerminal`

          What the client should do next.

          - `BetaManagedAgentsRetryStatusRetrying object`

            The server is retrying automatically. Client should wait; the same error type may fire again as retrying, then once as exhausted when the retry budget runs out.

          - `BetaManagedAgentsRetryStatusExhausted object`

            This turn is dead and the session returns to idle. Client may send a new prompt. User messages that the agent has not yet read stay queued for a later turn. If the session has `async_tools` enabled, it can stay `running` with no time limit. The client can send a new prompt before it goes idle, which can end open tool calls. It can also go idle with `requires_action` if a tool call still waits on the client.

          - `BetaManagedAgentsRetryStatusTerminal object`

            The session encountered a terminal error and will transition to `terminated` state.

      - `BetaManagedAgentsMCPAuthenticationFailedErrorObject object`

        Authentication to an MCP server failed.

        - `type: "mcp_authentication_failed_error"`

        - `mcp_server_name: string`

          Name of the MCP server that failed authentication.

        - `message: string`

          Human-readable error description.

        - `retry_status: BetaManagedAgentsRetryStatusRetrying or BetaManagedAgentsRetryStatusExhausted or BetaManagedAgentsRetryStatusTerminal`

          What the client should do next.

          - `BetaManagedAgentsRetryStatusRetrying object`

            The server is retrying automatically. Client should wait; the same error type may fire again as retrying, then once as exhausted when the retry budget runs out.

          - `BetaManagedAgentsRetryStatusExhausted object`

            This turn is dead and the session returns to idle. Client may send a new prompt. User messages that the agent has not yet read stay queued for a later turn. If the session has `async_tools` enabled, it can stay `running` with no time limit. The client can send a new prompt before it goes idle, which can end open tool calls. It can also go idle with `requires_action` if a tool call still waits on the client.

          - `BetaManagedAgentsRetryStatusTerminal object`

            The session encountered a terminal error and will transition to `terminated` state.

      - `BetaManagedAgentsToolUseLimitReachedErrorObject object`

        The turn stopped at one of two limits on tool use, not because a request failed. One limit is on tool-use rounds (one model response that calls tools, plus running those tools, is one round). The other is on model responses in a row that each request a single tool call and are cut off by the model's output or context limit before the call is complete. None of those calls runs. `message` states the limit that applied. The thread goes idle with `stop_reason: retries_exhausted` (a child thread then terminates); the next `user.message` starts a new turn. If the session has `async_tools` enabled, the thread can stay `running` first. It can also go idle with `requires_action`, without terminating, if a tool call still waits on the client.

        - `type: "tool_use_limit_reached_error"`

        - `message: string`

          Human-readable error description.

        - `retry_status: BetaManagedAgentsRetryStatusRetrying or BetaManagedAgentsRetryStatusExhausted or BetaManagedAgentsRetryStatusTerminal`

          What the client should do next.

          - `BetaManagedAgentsRetryStatusRetrying object`

            The server is retrying automatically. Client should wait; the same error type may fire again as retrying, then once as exhausted when the retry budget runs out.

          - `BetaManagedAgentsRetryStatusExhausted object`

            This turn is dead and the session returns to idle. Client may send a new prompt. User messages that the agent has not yet read stay queued for a later turn. If the session has `async_tools` enabled, it can stay `running` with no time limit. The client can send a new prompt before it goes idle, which can end open tool calls. It can also go idle with `requires_action` if a tool call still waits on the client.

          - `BetaManagedAgentsRetryStatusTerminal object`

            The session encountered a terminal error and will transition to `terminated` state.

      - `BetaManagedAgentsCompactionLimitReachedErrorObject object`

        The turn stopped because the context was compacted the maximum number of times in a row without the model producing a message or a tool call, not because a request failed. The thread goes idle with `stop_reason: retries_exhausted` (a child thread then terminates); the next `user.message` starts a new turn. If the session has `async_tools` enabled, the thread can stay `running` first. It can also go idle with `requires_action`, without terminating, if a tool call still waits on the client.

        - `type: "compaction_limit_reached_error"`

        - `message: string`

          Human-readable error description.

        - `retry_status: BetaManagedAgentsRetryStatusRetrying or BetaManagedAgentsRetryStatusExhausted or BetaManagedAgentsRetryStatusTerminal`

          What the client should do next.

          - `BetaManagedAgentsRetryStatusRetrying object`

            The server is retrying automatically. Client should wait; the same error type may fire again as retrying, then once as exhausted when the retry budget runs out.

          - `BetaManagedAgentsRetryStatusExhausted object`

            This turn is dead and the session returns to idle. Client may send a new prompt. User messages that the agent has not yet read stay queued for a later turn. If the session has `async_tools` enabled, it can stay `running` with no time limit. The client can send a new prompt before it goes idle, which can end open tool calls. It can also go idle with `requires_action` if a tool call still waits on the client.

          - `BetaManagedAgentsRetryStatusTerminal object`

            The session encountered a terminal error and will transition to `terminated` state.

      - `BetaManagedAgentsS3AccessDeniedErrorObject object`

        S3 refused the sandbox's execution role, or the bucket does not belong to the account that created the session. No tool runs in the sandbox until it starts successfully.

        - `type: "s3_access_denied_error"`

        - `message: string`

          Human-readable error description.

        - `path: string or null`

          The `mount_path` of the entry that failed. Null when it could not be identified.

        - `retry_status: BetaManagedAgentsRetryStatusRetrying or BetaManagedAgentsRetryStatusExhausted or BetaManagedAgentsRetryStatusTerminal`

          What the client should do next. Always `exhausted`. Fix the cause before trying again. This error can end a running turn with the stop reason `retries_exhausted`. To retry, send a new message, which tries the mounts and copies again. Messages the session already accepted are kept, so do not send them again. If the session is already idle, it keeps its stop reason, and no `session.status_idle` event follows.

          - `BetaManagedAgentsRetryStatusRetrying object`

            The server is retrying automatically. Client should wait; the same error type may fire again as retrying, then once as exhausted when the retry budget runs out.

          - `BetaManagedAgentsRetryStatusExhausted object`

            This turn is dead and the session returns to idle. Client may send a new prompt. User messages that the agent has not yet read stay queued for a later turn. If the session has `async_tools` enabled, it can stay `running` with no time limit. The client can send a new prompt before it goes idle, which can end open tool calls. It can also go idle with `requires_action` if a tool call still waits on the client.

          - `BetaManagedAgentsRetryStatusTerminal object`

            The session encountered a terminal error and will transition to `terminated` state.

      - `BetaManagedAgentsS3NotFoundErrorObject object`

        The bucket of a mount, or the object of a copy, does not exist. No tool runs in the sandbox until it starts successfully.

        - `type: "s3_not_found_error"`

        - `message: string`

          Human-readable error description.

        - `path: string or null`

          The `mount_path` of the entry that failed. Null when it could not be identified.

        - `retry_status: BetaManagedAgentsRetryStatusRetrying or BetaManagedAgentsRetryStatusExhausted or BetaManagedAgentsRetryStatusTerminal`

          What the client should do next. Always `exhausted`. Fix the cause before trying again. This error can end a running turn with the stop reason `retries_exhausted`. To retry, send a new message, which tries the mounts and copies again. Messages the session already accepted are kept, so do not send them again. If the session is already idle, it keeps its stop reason, and no `session.status_idle` event follows.

          - `BetaManagedAgentsRetryStatusRetrying object`

            The server is retrying automatically. Client should wait; the same error type may fire again as retrying, then once as exhausted when the retry budget runs out.

          - `BetaManagedAgentsRetryStatusExhausted object`

            This turn is dead and the session returns to idle. Client may send a new prompt. User messages that the agent has not yet read stay queued for a later turn. If the session has `async_tools` enabled, it can stay `running` with no time limit. The client can send a new prompt before it goes idle, which can end open tool calls. It can also go idle with `requires_action` if a tool call still waits on the client.

          - `BetaManagedAgentsRetryStatusTerminal object`

            The session encountered a terminal error and will transition to `terminated` state.

      - `BetaManagedAgentsS3MountErrorObject object`

        A mount failed, and no more specific error type describes the cause. It can also be sent, with a null `path`, when the sandbox is not ready in time. No tool runs in the sandbox until it starts successfully.

        - `type: "s3_mount_error"`

        - `message: string`

          Human-readable error description.

        - `path: string or null`

          The `mount_path` of the entry that failed. Null when it could not be identified.

        - `retry_status: BetaManagedAgentsRetryStatusRetrying or BetaManagedAgentsRetryStatusExhausted or BetaManagedAgentsRetryStatusTerminal`

          What the client should do next. Always `exhausted`. Fix the cause, if there is one, before trying again. This error can end a running turn with the stop reason `retries_exhausted`. To retry, send a new message, which tries the mounts and copies again. Messages the session already accepted are kept, so do not send them again. If the session is already idle, it keeps its stop reason, and no `session.status_idle` event follows. If the sandbox stopped while a tool call was running and the retry fails too, create a new session.

          - `BetaManagedAgentsRetryStatusRetrying object`

            The server is retrying automatically. Client should wait; the same error type may fire again as retrying, then once as exhausted when the retry budget runs out.

          - `BetaManagedAgentsRetryStatusExhausted object`

            This turn is dead and the session returns to idle. Client may send a new prompt. User messages that the agent has not yet read stay queued for a later turn. If the session has `async_tools` enabled, it can stay `running` with no time limit. The client can send a new prompt before it goes idle, which can end open tool calls. It can also go idle with `requires_action` if a tool call still waits on the client.

          - `BetaManagedAgentsRetryStatusTerminal object`

            The session encountered a terminal error and will transition to `terminated` state.

      - `BetaManagedAgentsS3CopyErrorObject object`

        A copy failed, and no more specific error type describes the cause. An object over the `s3_object` size limits is one such cause. No tool runs in the sandbox until it starts successfully.

        - `type: "s3_copy_error"`

        - `message: string`

          Human-readable error description.

        - `path: string or null`

          The `mount_path` of the entry that failed. Null when it could not be identified.

        - `retry_status: BetaManagedAgentsRetryStatusRetrying or BetaManagedAgentsRetryStatusExhausted or BetaManagedAgentsRetryStatusTerminal`

          What the client should do next. Always `exhausted`. Fix the cause before trying again. This error can end a running turn with the stop reason `retries_exhausted`. To retry, send a new message, which tries the mounts and copies again. Messages the session already accepted are kept, so do not send them again. If the session is already idle, it keeps its stop reason, and no `session.status_idle` event follows.

          - `BetaManagedAgentsRetryStatusRetrying object`

            The server is retrying automatically. Client should wait; the same error type may fire again as retrying, then once as exhausted when the retry budget runs out.

          - `BetaManagedAgentsRetryStatusExhausted object`

            This turn is dead and the session returns to idle. Client may send a new prompt. User messages that the agent has not yet read stay queued for a later turn. If the session has `async_tools` enabled, it can stay `running` with no time limit. The client can send a new prompt before it goes idle, which can end open tool calls. It can also go idle with `requires_action` if a tool call still waits on the client.

          - `BetaManagedAgentsRetryStatusTerminal object`

            The session encountered a terminal error and will transition to `terminated` state.

      - `BetaManagedAgentsMountPathConflictErrorObject object`

        The `mount_path` of an `s3_mount` or `s3_object` is at, above, or under a mount the sandbox already holds. An `s3_object` under storage kept for this session alone, such as AgentCore session storage, is not a conflict. A retry cannot clear the conflict: create a new session with another path, or change the sandbox.

        - `type: "mount_path_conflict_error"`

        - `message: string`

          Human-readable error description.

        - `path: string or null`

          The `mount_path` of the entry that failed. Null when it could not be identified.

        - `retry_status: BetaManagedAgentsRetryStatusRetrying or BetaManagedAgentsRetryStatusExhausted or BetaManagedAgentsRetryStatusTerminal`

          What the client should do next. Always `exhausted`. Create a new session with another path, or change the sandbox. This error can end a running turn with the stop reason `retries_exhausted`. If the session is already idle, it keeps its stop reason, and no `session.status_idle` event follows.

          - `BetaManagedAgentsRetryStatusRetrying object`

            The server is retrying automatically. Client should wait; the same error type may fire again as retrying, then once as exhausted when the retry budget runs out.

          - `BetaManagedAgentsRetryStatusExhausted object`

            This turn is dead and the session returns to idle. Client may send a new prompt. User messages that the agent has not yet read stay queued for a later turn. If the session has `async_tools` enabled, it can stay `running` with no time limit. The client can send a new prompt before it goes idle, which can end open tool calls. It can also go idle with `requires_action` if a tool call still waits on the client.

          - `BetaManagedAgentsRetryStatusTerminal object`

            The session encountered a terminal error and will transition to `terminated` state.

      - `BetaManagedAgentsWorkingDirectoryErrorObject object`

        `working_directory` does not exist, and the user the session's tools run as may not create it. A retry cannot clear it: create a new session with another path, or change the sandbox.

        - `type: "working_directory_error"`

        - `message: string`

          Human-readable error description.

        - `path: string or null`

          The session's `working_directory`. Null when it could not be identified.

        - `retry_status: BetaManagedAgentsRetryStatusRetrying or BetaManagedAgentsRetryStatusExhausted or BetaManagedAgentsRetryStatusTerminal`

          What the client should do next. Always `exhausted`. Create a new session with another path, or change the sandbox. This error can end a running turn with the stop reason `retries_exhausted`. If the session is already idle, it keeps its stop reason, and no `session.status_idle` event follows.

          - `BetaManagedAgentsRetryStatusRetrying object`

            The server is retrying automatically. Client should wait; the same error type may fire again as retrying, then once as exhausted when the retry budget runs out.

          - `BetaManagedAgentsRetryStatusExhausted object`

            This turn is dead and the session returns to idle. Client may send a new prompt. User messages that the agent has not yet read stay queued for a later turn. If the session has `async_tools` enabled, it can stay `running` with no time limit. The client can send a new prompt before it goes idle, which can end open tool calls. It can also go idle with `requires_action` if a tool call still waits on the client.

          - `BetaManagedAgentsRetryStatusTerminal object`

            The session encountered a terminal error and will transition to `terminated` state.

    - `processed_at: string`

      Timestamp when the error occurred.

      format: date-time

  - `BetaManagedAgentsSessionStatusRescheduledEvent object`

    Indicates the session is recovering from an error state and is rescheduled for execution.

    - `type: "session.status_rescheduled"`

    - `id: string`

      Unique identifier for this event.

    - `processed_at: string`

      Timestamp of status change.

      format: date-time

  - `BetaManagedAgentsSessionStatusRunningEvent object`

    Indicates the session is actively running and the agent is working.

    - `type: "session.status_running"`

    - `id: string`

      Unique identifier for this event.

    - `processed_at: string`

      Timestamp of status change.

      format: date-time

  - `BetaManagedAgentsSessionStatusIdleEvent object`

    Indicates the agent has paused and is awaiting user input.

    - `type: "session.status_idle"`

    - `id: string`

      Unique identifier for this event.

    - `processed_at: string`

      Timestamp of status change.

      format: date-time

    - `stop_details: BetaManagedAgentsSessionRefusalStopDetails or null`

      Structured information about why the session stopped. `null` when there is nothing more to report.

      - `type: "refusal"`

      - `category: "cyber" or "bio" or "frontier_llm" or 3 more or null`

        The policy category that triggered the refusal, or `null` when there is no named category. New values can be added over time.

        - `"cyber"`

        - `"bio"`

        - `"frontier_llm"`

        - `"reasoning_extraction"`

        - `"general_harms"`

        - `"cryptanalysis"`

      - `explanation: string or null`

        Human-readable explanation of the refusal, or `null` when none is available. The wording can change, so do not parse it.

    - `stop_reason: BetaManagedAgentsSessionEndTurn or BetaManagedAgentsSessionRequiresAction or BetaManagedAgentsSessionRetriesExhausted or 2 more`

      - `BetaManagedAgentsSessionEndTurn object`

        The agent completed its turn naturally and is ready for the next user message.

        - `type: "end_turn"`

      - `BetaManagedAgentsSessionRequiresAction object`

        The agent is idle waiting on one or more blocking user-input events (tool confirmation, custom tool result, etc.). Resolving all of them transitions the session back to running. If the session has `async_tools` enabled, it can also go back to running after some of them are resolved, after an accepted `user.message`, or with no input from the client.

        - `type: "requires_action"`

        - `event_ids: array of string`

          The ids of events the agent is blocked on. Resolving fewer than all re-emits `session.status_idle` with the remainder. If the session has `async_tools` enabled, it can go to `running` first, and the next idle event can list other ids. Several idle events can list the same id, so execute each call only once.

      - `BetaManagedAgentsSessionRetriesExhausted object`

        The turn ended because repeated errors exhausted the retry budget or an error escalated to `retry_status: 'exhausted'`.

        - `type: "retries_exhausted"`

      - `BetaManagedAgentsSessionBudgetReached object`

        The agent stopped because the session's tracked list cost reached its budget, or because its usage includes a model with no list price (which the budget cannot measure). Raise the budget to continue — or, if raising is rejected because a model has no list price, remove the budget.

        - `type: "budget_reached"`

      - `BetaManagedAgentsSessionRefusal object`

        The turn ended because the model's response was refused, for example by a safety classifier.

        - `type: "refusal"`

  - `BetaManagedAgentsSessionStatusTerminatedEvent object`

    Indicates the session has terminated, either due to an error or completion.

    - `type: "session.status_terminated"`

    - `id: string`

      Unique identifier for this event.

    - `processed_at: string`

      Timestamp of status change.

      format: date-time

  - `BetaManagedAgentsSessionThreadCreatedEvent object`

    Emitted when a child thread is created. Written to the parent thread's output stream so clients observing the session see child creation.

    - `type: "session.thread_created"`

    - `id: string`

      Unique identifier for this event.

    - `agent_name: string`

      Name of the callable agent the thread runs.

    - `processed_at: string`

      Timestamp when the thread was created.

      format: date-time

    - `session_thread_id: string`

      Public `sthr_` ID of the newly created thread.

    - `workflow_run_id: string or null`

      Identifier of the workflow run that created the thread, or `null` for any other thread.

  - `BetaManagedAgentsSessionThreadStatusRunningEvent object`

    A session thread has begun executing. Emitted on the thread's own stream and cross-posted to the primary stream for child threads.

    - `type: "session.thread_status_running"`

    - `id: string`

      Unique identifier for this event.

    - `agent_name: string`

      Name of the agent the thread runs.

    - `processed_at: string`

      Timestamp of the status transition.

      format: date-time

    - `session_thread_id: string`

      Public sthr_ ID of the thread that started running.

  - `BetaManagedAgentsSessionThreadStatusIdleEvent object`

    A session thread has yielded and is awaiting input. Emitted on the thread's own stream and cross-posted to the primary stream for child threads.

    - `type: "session.thread_status_idle"`

    - `id: string`

      Unique identifier for this event.

    - `agent_name: string`

      Name of the agent the thread runs.

    - `processed_at: string`

      Timestamp of the status transition.

      format: date-time

    - `session_thread_id: string`

      Public sthr_ ID of the thread that went idle.

    - `stop_details: BetaManagedAgentsSessionRefusalStopDetails or null`

      Structured information about why the thread stopped. `null` when there is nothing more to report.

    - `stop_reason: BetaManagedAgentsSessionEndTurn or BetaManagedAgentsSessionRequiresAction or BetaManagedAgentsSessionRetriesExhausted or 2 more`

      - `BetaManagedAgentsSessionEndTurn object`

        The agent completed its turn naturally and is ready for the next user message.

      - `BetaManagedAgentsSessionRequiresAction object`

        The agent is idle waiting on one or more blocking user-input events (tool confirmation, custom tool result, etc.). Resolving all of them transitions the session back to running. If the session has `async_tools` enabled, it can also go back to running after some of them are resolved, after an accepted `user.message`, or with no input from the client.

      - `BetaManagedAgentsSessionRetriesExhausted object`

        The turn ended because repeated errors exhausted the retry budget or an error escalated to `retry_status: 'exhausted'`.

      - `BetaManagedAgentsSessionBudgetReached object`

        The agent stopped because the session's tracked list cost reached its budget, or because its usage includes a model with no list price (which the budget cannot measure). Raise the budget to continue — or, if raising is rejected because a model has no list price, remove the budget.

      - `BetaManagedAgentsSessionRefusal object`

        The turn ended because the model's response was refused, for example by a safety classifier.

  - `BetaManagedAgentsSessionThreadStatusTerminatedEvent object`

    A session thread has terminated and will accept no further input. Emitted on the thread's own stream and cross-posted to the primary stream for child threads.

    - `type: "session.thread_status_terminated"`

    - `id: string`

      Unique identifier for this event.

    - `agent_name: string`

      Name of the agent the thread runs.

    - `processed_at: string`

      Timestamp of the status transition.

      format: date-time

    - `session_thread_id: string`

      Public sthr_ ID of the thread that terminated.

  - `BetaManagedAgentsSessionThreadStatusRescheduledEvent object`

    A session thread hit a transient error and is retrying automatically. Emitted on the thread's own stream and cross-posted to the primary stream for child threads.

    - `type: "session.thread_status_rescheduled"`

    - `id: string`

      Unique identifier for this event.

    - `agent_name: string`

      Name of the agent the thread runs.

    - `processed_at: string`

      Timestamp of the status transition.

      format: date-time

    - `session_thread_id: string`

      Public sthr_ ID of the thread that is retrying.

  - `BetaManagedAgentsBedrockSessionUpdatedEvent object`

    Emitted when a session update changed at least one field. The new configuration applies from the next turn.

    - `type: "session.updated"`

    - `id: string`

      Unique identifier for this event.

      pattern: ^sevt_(local_)?01[1-9A-HJ-NP-Za-km-z]{22}$

    - `processed_at: string`

      Timestamp when the update was applied.

      format: date-time

    - `sent_by: BetaManagedAgentsCallerIdentity or null`

      The caller that made the update. Null when none was recorded.

    - `agent: optional BetaManagedAgentsBedrockSessionAgent`

      The session's effective agent configuration after the update. Present only when the update changed `agent` (tools or mcp_servers); when present it is the full materialised snapshot, not a diff.

      - `type: "agent"`

      - `id: string`

        Unique identifier of the agent.

      - `description: string or null`

        Description of what the agent does. Null if unset.

      - `mcp_servers: array of BetaManagedAgentsGatewayMCPServer`

        MCP servers the agent connects to.

        - `BetaManagedAgentsAWSAgentCoreGatewayMCPServer object`

          MCP server connection through an Amazon Bedrock AgentCore gateway as returned in API responses.

          - `type: "aws_agentcore_gateway"`

          - `gateway_arn: string`

            ARN of the gateway.

          - `name: string`

            Unique name of this server, referenced by mcp_toolset configurations.

      - `model: BetaManagedAgentsModelConfig`

        Model the agent uses.

        - `id: BetaManagedAgentsModel`

          The model that will power your agent.

          See [models](https://docs.anthropic.com/en/docs/models-overview) for additional details and options.

          - `"claude-opus-5-6"`

            Powerful intelligence for coding, knowledge work, and long-running agents

          - `"claude-sonnet-5-6"`

            Efficient model for coding and agents

          - `"claude-fable-5-2"`

            Built for the most ambitious work in coding, enterprise workflows, and the sciences

          - `"claude-haiku-5-5"`

            Fastest model for high-volume, real-time tasks

          - `"claude-sonnet-5-5"`

            Efficient model for coding and agents

          - `"claude-opus-5-5"`

            Powerful intelligence for coding, knowledge work, and long-running agents

          - `"claude-fable-5-1"`

            Frontier intelligence for ambitious tasks across coding, scientific discovery, and enterprise workflows

          - `"claude-sonnet-5"`

            Efficient model for coding and agents

          - `"claude-fable-5"`

            Next generation of intelligence for the hardest knowledge work and coding problems

          - `"claude-opus-5"`

            Powerful intelligence for long-running agents and coding

          - `"claude-opus-4-8"`

            Powerful intelligence for long-running agents and coding

          - `"claude-opus-4-7"`

            Powerful intelligence for long-running agents and coding

          - `"claude-opus-4-6"`

            Powerful intelligence for long-running agents and coding

          - `"claude-sonnet-4-6"`

            Best combination of speed and intelligence

          - `"claude-haiku-4-5"`

          - `"claude-haiku-4-5-20251001"`

          - `"claude-opus-4-5"`

            **Deprecated**: Will reach end-of-life on January 22, 2027. Please migrate to claude-opus-5-5. Visit https://docs.anthropic.com/en/docs/resources/model-deprecations for more information.

            Powerful intelligence for long-running agents and coding

          - `"claude-opus-4-5-20251101"`

            **Deprecated**: Will reach end-of-life on January 22, 2027. Please migrate to claude-opus-5-5. Visit https://docs.anthropic.com/en/docs/resources/model-deprecations for more information.

            Powerful intelligence for long-running agents and coding

          - `string`

        - `effort: optional BetaManagedAgentsEffortLow or BetaManagedAgentsEffortMedium or BetaManagedAgentsEffortHigh or 2 more`

          How hard Claude works on each inference call. One of `low`, `medium`, `high`, `xhigh`, `max`. Always present; resolved to the per-model default at save time when not supplied.

          - `BetaManagedAgentsEffortLow object`

            Low effort. Favors latency over reasoning depth.

            - `type: "low"`

          - `BetaManagedAgentsEffortMedium object`

            Medium effort. Balances latency and reasoning depth.

            - `type: "medium"`

          - `BetaManagedAgentsEffortHigh object`

            High effort. Favors reasoning depth.

            - `type: "high"`

          - `BetaManagedAgentsEffortXHigh object`

            Extra-high effort. Not all models accept this level.

            - `type: "xhigh"`

          - `BetaManagedAgentsEffortMax object`

            Maximum effort. Favors reasoning depth over latency.

            - `type: "max"`

        - `inference_geo: optional string`

          Geographic region for model inference. When unset, requests fall through to the workspace's default_inference_geo.

        - `speed: optional "standard" or "fast"`

          Inference speed mode. `fast` provides significantly faster output token generation at premium pricing. Defaults to `standard`. Not all models support `fast`; invalid combinations are rejected at create time.

          - `"standard"`

          - `"fast"`

      - `multiagent: BetaManagedAgentsBedrockSessionMultiagent or null`

        Resolved multiagent orchestration configuration. Null when the agent is single-threaded.

        - `BetaManagedAgentsBedrockSessionMultiagentCoordinator object`

          Resolved coordinator topology with full agent definitions for each roster member.

          - `type: "coordinator"`

          - `agents: array of BetaManagedAgentsBedrockSessionRosterEntry`

            Full `agent` definitions the coordinator may spawn as session threads.

            - `BetaManagedAgentsBedrockSessionThreadAgent object`

              Resolved `agent` definition for a single `session_thread` on Amazon Bedrock. Snapshot of the agent at thread creation time. The multiagent roster is not repeated here; read it from the session's `agent`.

              - `type: "agent"`

              - `id: string`

                Unique identifier of the agent.

              - `description: string or null`

                Description of what the agent does. Null if unset.

              - `mcp_servers: array of BetaManagedAgentsGatewayMCPServer`

                MCP servers the agent connects to.

                - `BetaManagedAgentsAWSAgentCoreGatewayMCPServer object`

                  MCP server connection through an Amazon Bedrock AgentCore gateway as returned in API responses.

              - `model: BetaManagedAgentsModelConfig`

                Model the agent uses.

              - `name: string`

                Human-readable name of the agent.

              - `skills: array of BetaManagedAgentsSandboxSkill`

                Folders of skills available to the agent, with `{session_id}` filled in.

                - `BetaManagedAgentsSandboxPathSkill object`

                  A folder in the session's sandbox that contains skills, as returned in API responses.

                  - `type: "sandbox_path"`

                  - `path: string`

                    Absolute path of the folder.

                - `BetaManagedAgentsS3MountSkill object`

                  An S3 folder that contains skills, as returned in API responses.

                  - `type: "s3_mount"`

                  - `mount_path: string`

                    Where the folder is mounted in the sandbox.

                  - `region: string`

                    AWS Region of the bucket.

                  - `s3_uri: string`

                    The S3 folder, with exactly one trailing `/`. `{session_id}` is returned as written.

              - `system: string or null`

                System prompt. Null if unset.

              - `tools: array of BetaManagedAgentsBedrockAgentTool`

                Tool configurations available to the agent.

                - `BetaManagedAgentsAgentToolset20260401 object`

                  - `type: "agent_toolset_20260401"`

                  - `configs: array of BetaManagedAgentsAgentToolConfig`

                    - `BetaManagedAgentsBashToolConfig object`

                      Configuration for the bash tool.

                      - `type: "bash"`

                      - `enabled: boolean`

                      - `name: "bash"`

                      - `permission_policy: BetaManagedAgentsAlwaysAllowPolicy or BetaManagedAgentsAlwaysAskPolicy or BetaManagedAgentsAutoPolicy`

                        Permission policy for tool execution.

                        - `BetaManagedAgentsAlwaysAllowPolicy object`

                          Tool calls are automatically approved without user confirmation.

                          - `type: "always_allow"`

                        - `BetaManagedAgentsAlwaysAskPolicy object`

                          Tool calls require user confirmation before execution.

                          - `type: "always_ask"`

                        - `BetaManagedAgentsAutoPolicy object`

                          The server decides each tool call individually: it judges, from the tool, its input, and the session content so far, whether the call is safe to execute or high-risk, and evaluates it to allow when judged safe and to deny when judged high-risk. A call the server cannot reach a judgement on evaluates to ask, or for some causes to deny, for example when the organization is out of credits or has reached a spend limit.

                          - `type: "auto"`

                    - `BetaManagedAgentsEditToolConfig object`

                      Configuration for the edit tool.

                      - `type: "edit"`

                      - `enabled: boolean`

                      - `name: "edit"`

                      - `permission_policy: BetaManagedAgentsAlwaysAllowPolicy or BetaManagedAgentsAlwaysAskPolicy or BetaManagedAgentsAutoPolicy`

                        Permission policy for tool execution.

                        - `BetaManagedAgentsAlwaysAllowPolicy object`

                          Tool calls are automatically approved without user confirmation.

                        - `BetaManagedAgentsAlwaysAskPolicy object`

                          Tool calls require user confirmation before execution.

                        - `BetaManagedAgentsAutoPolicy object`

                          The server decides each tool call individually: it judges, from the tool, its input, and the session content so far, whether the call is safe to execute or high-risk, and evaluates it to allow when judged safe and to deny when judged high-risk. A call the server cannot reach a judgement on evaluates to ask, or for some causes to deny, for example when the organization is out of credits or has reached a spend limit.

                    - `BetaManagedAgentsReadToolConfig object`

                      Configuration for the read tool.

                      - `type: "read"`

                      - `enabled: boolean`

                      - `name: "read"`

                      - `permission_policy: BetaManagedAgentsAlwaysAllowPolicy or BetaManagedAgentsAlwaysAskPolicy or BetaManagedAgentsAutoPolicy`

                        Permission policy for tool execution.

                        - `BetaManagedAgentsAlwaysAllowPolicy object`

                          Tool calls are automatically approved without user confirmation.

                        - `BetaManagedAgentsAlwaysAskPolicy object`

                          Tool calls require user confirmation before execution.

                        - `BetaManagedAgentsAutoPolicy object`

                          The server decides each tool call individually: it judges, from the tool, its input, and the session content so far, whether the call is safe to execute or high-risk, and evaluates it to allow when judged safe and to deny when judged high-risk. A call the server cannot reach a judgement on evaluates to ask, or for some causes to deny, for example when the organization is out of credits or has reached a spend limit.

                    - `BetaManagedAgentsWriteToolConfig object`

                      Configuration for the write tool.

                      - `type: "write"`

                      - `enabled: boolean`

                      - `name: "write"`

                      - `permission_policy: BetaManagedAgentsAlwaysAllowPolicy or BetaManagedAgentsAlwaysAskPolicy or BetaManagedAgentsAutoPolicy`

                        Permission policy for tool execution.

                        - `BetaManagedAgentsAlwaysAllowPolicy object`

                          Tool calls are automatically approved without user confirmation.

                        - `BetaManagedAgentsAlwaysAskPolicy object`

                          Tool calls require user confirmation before execution.

                        - `BetaManagedAgentsAutoPolicy object`

                          The server decides each tool call individually: it judges, from the tool, its input, and the session content so far, whether the call is safe to execute or high-risk, and evaluates it to allow when judged safe and to deny when judged high-risk. A call the server cannot reach a judgement on evaluates to ask, or for some causes to deny, for example when the organization is out of credits or has reached a spend limit.

                    - `BetaManagedAgentsGlobToolConfig object`

                      Configuration for the glob tool.

                      - `type: "glob"`

                      - `enabled: boolean`

                      - `name: "glob"`

                      - `permission_policy: BetaManagedAgentsAlwaysAllowPolicy or BetaManagedAgentsAlwaysAskPolicy or BetaManagedAgentsAutoPolicy`

                        Permission policy for tool execution.

                        - `BetaManagedAgentsAlwaysAllowPolicy object`

                          Tool calls are automatically approved without user confirmation.

                        - `BetaManagedAgentsAlwaysAskPolicy object`

                          Tool calls require user confirmation before execution.

                        - `BetaManagedAgentsAutoPolicy object`

                          The server decides each tool call individually: it judges, from the tool, its input, and the session content so far, whether the call is safe to execute or high-risk, and evaluates it to allow when judged safe and to deny when judged high-risk. A call the server cannot reach a judgement on evaluates to ask, or for some causes to deny, for example when the organization is out of credits or has reached a spend limit.

                    - `BetaManagedAgentsGrepToolConfig object`

                      Configuration for the grep tool.

                      - `type: "grep"`

                      - `enabled: boolean`

                      - `name: "grep"`

                      - `permission_policy: BetaManagedAgentsAlwaysAllowPolicy or BetaManagedAgentsAlwaysAskPolicy or BetaManagedAgentsAutoPolicy`

                        Permission policy for tool execution.

                        - `BetaManagedAgentsAlwaysAllowPolicy object`

                          Tool calls are automatically approved without user confirmation.

                        - `BetaManagedAgentsAlwaysAskPolicy object`

                          Tool calls require user confirmation before execution.

                        - `BetaManagedAgentsAutoPolicy object`

                          The server decides each tool call individually: it judges, from the tool, its input, and the session content so far, whether the call is safe to execute or high-risk, and evaluates it to allow when judged safe and to deny when judged high-risk. A call the server cannot reach a judgement on evaluates to ask, or for some causes to deny, for example when the organization is out of credits or has reached a spend limit.

                    - `BetaManagedAgentsWebFetchToolConfig object`

                      Configuration for the web_fetch tool.

                      - `type: "web_fetch"`

                      - `enabled: boolean`

                      - `name: "web_fetch"`

                      - `permission_policy: BetaManagedAgentsAlwaysAllowPolicy or BetaManagedAgentsAlwaysAskPolicy or BetaManagedAgentsAutoPolicy`

                        Permission policy for tool execution.

                        - `BetaManagedAgentsAlwaysAllowPolicy object`

                          Tool calls are automatically approved without user confirmation.

                        - `BetaManagedAgentsAlwaysAskPolicy object`

                          Tool calls require user confirmation before execution.

                        - `BetaManagedAgentsAutoPolicy object`

                          The server decides each tool call individually: it judges, from the tool, its input, and the session content so far, whether the call is safe to execute or high-risk, and evaluates it to allow when judged safe and to deny when judged high-risk. A call the server cannot reach a judgement on evaluates to ask, or for some causes to deny, for example when the organization is out of credits or has reached a spend limit.

                      - `url_sources: BetaManagedAgentsWebFetchURLSources or null`

                        Which sources contribute URLs the tool may fetch, always in the object form. Null when not set, which allows every source.

                        - `client_tool_results: BetaManagedAgentsWebFetchURLSourceToolFilter or null`

                          Which custom tools' results contribute URLs that may be fetched. Null when not set, which allows every custom tool's results.

                          - `BetaManagedAgentsWebFetchURLSourceAll object`

                            Every URL from this source may be fetched. This is the default.

                            - `type: "all"`

                          - `BetaManagedAgentsWebFetchURLSourceNone object`

                            This source contributes no URLs that may be fetched.

                            - `type: "none"`

                          - `BetaManagedAgentsWebFetchURLSourceOnly object`

                            Only the named tools' results contribute URLs that may be fetched.

                            - `type: "only"`

                            - `tools: array of BetaManagedAgentsWebFetchURLSourceToolReference`

                              The tools whose results contribute. Between 1 and 128 entries, each with a different name. An empty list is rejected; use "none" to allow no tool's results.

                              - `type: "tool_reference"`

                                Must be "tool_reference".

                              - `name: string`

                                Name of the tool. Compared exactly, so upper and lower case letters are different.

                                minLength: 1, maxLength: 128

                          - `BetaManagedAgentsWebFetchURLSourceExcept object`

                            Every tool's results contribute URLs that may be fetched, except the named tools' results.

                            - `type: "except"`

                            - `tools: array of BetaManagedAgentsWebFetchURLSourceToolReference`

                              The tools whose results do not contribute. Between 1 and 128 entries, each with a different name. An empty list is rejected; use "all" to leave out no tool's results.

                              - `type: "tool_reference"`

                                Must be "tool_reference".

                              - `name: string`

                                Name of the tool. Compared exactly, so upper and lower case letters are different.

                                minLength: 1, maxLength: 128

                        - `server_tool_results: BetaManagedAgentsWebFetchURLSourceToolFilter or null`

                          Which of the web_search and web_fetch tools' results contribute URLs that may be fetched. Null when not set, which allows both.

                        - `user_input: BetaManagedAgentsWebFetchURLSourceUserInput or null`

                          Whether URLs in the text of user messages may be fetched. Null when not set, which allows them.

                          - `BetaManagedAgentsWebFetchURLSourceAll object`

                            Every URL from this source may be fetched. This is the default.

                          - `BetaManagedAgentsWebFetchURLSourceNone object`

                            This source contributes no URLs that may be fetched.

                      - `allowed_domains: optional array of string`

                      - `blocked_domains: optional array of string`

                      - `max_content_tokens: optional number or null`

                        format: int32

                    - `BetaManagedAgentsWebSearchToolConfig object`

                      Configuration for the web_search tool.

                      - `type: "web_search"`

                      - `enabled: boolean`

                      - `name: "web_search"`

                      - `permission_policy: BetaManagedAgentsAlwaysAllowPolicy or BetaManagedAgentsAlwaysAskPolicy or BetaManagedAgentsAutoPolicy`

                        Permission policy for tool execution.

                        - `BetaManagedAgentsAlwaysAllowPolicy object`

                          Tool calls are automatically approved without user confirmation.

                        - `BetaManagedAgentsAlwaysAskPolicy object`

                          Tool calls require user confirmation before execution.

                        - `BetaManagedAgentsAutoPolicy object`

                          The server decides each tool call individually: it judges, from the tool, its input, and the session content so far, whether the call is safe to execute or high-risk, and evaluates it to allow when judged safe and to deny when judged high-risk. A call the server cannot reach a judgement on evaluates to ask, or for some causes to deny, for example when the organization is out of credits or has reached a spend limit.

                      - `allowed_domains: optional array of string`

                      - `blocked_domains: optional array of string`

                      - `user_location: optional BetaManagedAgentsUserLocation or null`

                        Approximate user location for search result localization.

                        - `type: "approximate"`

                          Location precision. Only "approximate" is supported.

                        - `city: optional string or null`

                          City name.

                          minLength: 1, maxLength: 255

                        - `country: optional string or null`

                          Two-letter ISO 3166-1 country code, uppercase.

                          pattern: ^[A-Z]{2}$

                        - `region: optional string or null`

                          Region or state name.

                          minLength: 1, maxLength: 255

                        - `timezone: optional string or null`

                          IANA timezone identifier, e.g. "America/Los_Angeles".

                          minLength: 1, maxLength: 255

                  - `default_config: BetaManagedAgentsAgentToolsetDefaultConfig`

                    Resolved default configuration for agent tools.

                    - `enabled: boolean`

                    - `permission_policy: BetaManagedAgentsAlwaysAllowPolicy or BetaManagedAgentsAlwaysAskPolicy or BetaManagedAgentsAutoPolicy`

                      Permission policy for tool execution.

                      - `BetaManagedAgentsAlwaysAllowPolicy object`

                        Tool calls are automatically approved without user confirmation.

                      - `BetaManagedAgentsAlwaysAskPolicy object`

                        Tool calls require user confirmation before execution.

                      - `BetaManagedAgentsAutoPolicy object`

                        The server decides each tool call individually: it judges, from the tool, its input, and the session content so far, whether the call is safe to execute or high-risk, and evaluates it to allow when judged safe and to deny when judged high-risk. A call the server cannot reach a judgement on evaluates to ask, or for some causes to deny, for example when the organization is out of credits or has reached a spend limit.

                - `BetaManagedAgentsMCPToolset object`

                  - `type: "mcp_toolset"`

                  - `configs: array of BetaManagedAgentsMCPToolConfig`

                    - `enabled: boolean`

                    - `name: string`

                    - `permission_policy: BetaManagedAgentsAlwaysAllowPolicy or BetaManagedAgentsAlwaysAskPolicy or BetaManagedAgentsAutoPolicy`

                      Permission policy for tool execution.

                      - `BetaManagedAgentsAlwaysAllowPolicy object`

                        Tool calls are automatically approved without user confirmation.

                      - `BetaManagedAgentsAlwaysAskPolicy object`

                        Tool calls require user confirmation before execution.

                      - `BetaManagedAgentsAutoPolicy object`

                        The server decides each tool call individually: it judges, from the tool, its input, and the session content so far, whether the call is safe to execute or high-risk, and evaluates it to allow when judged safe and to deny when judged high-risk. A call the server cannot reach a judgement on evaluates to ask, or for some causes to deny, for example when the organization is out of credits or has reached a spend limit.

                  - `default_config: BetaManagedAgentsMCPToolsetDefaultConfig`

                    Resolved default configuration for all tools from an MCP server.

                    - `enabled: boolean`

                    - `permission_policy: BetaManagedAgentsAlwaysAllowPolicy or BetaManagedAgentsAlwaysAskPolicy or BetaManagedAgentsAutoPolicy`

                      Permission policy for tool execution.

                      - `BetaManagedAgentsAlwaysAllowPolicy object`

                        Tool calls are automatically approved without user confirmation.

                      - `BetaManagedAgentsAlwaysAskPolicy object`

                        Tool calls require user confirmation before execution.

                      - `BetaManagedAgentsAutoPolicy object`

                        The server decides each tool call individually: it judges, from the tool, its input, and the session content so far, whether the call is safe to execute or high-risk, and evaluates it to allow when judged safe and to deny when judged high-risk. A call the server cannot reach a judgement on evaluates to ask, or for some causes to deny, for example when the organization is out of credits or has reached a spend limit.

                  - `mcp_server_name: string`

                - `BetaManagedAgentsCustomTool object`

                  A custom tool as returned in API responses.

                  - `type: "custom"`

                  - `description: string`

                  - `input_schema: BetaManagedAgentsCustomToolInputSchema`

                    JSON Schema for custom tool input parameters.

                    - `type: "object"`

                    - `properties: optional map[unknown] or null`

                    - `required: optional array of string or null`

                  - `name: string`

                  - `permission_policy: optional BetaManagedAgentsAlwaysAllowPolicy or BetaManagedAgentsAlwaysAskPolicy or BetaManagedAgentsAutoPolicy`

                    Permission policy for this tool. Can be absent when none was set, which means always_allow.

                    - `BetaManagedAgentsAlwaysAllowPolicy object`

                      Tool calls are automatically approved without user confirmation.

                    - `BetaManagedAgentsAlwaysAskPolicy object`

                      Tool calls require user confirmation before execution.

                    - `BetaManagedAgentsAutoPolicy object`

                      The server decides each tool call individually: it judges, from the tool, its input, and the session content so far, whether the call is safe to execute or high-risk, and evaluates it to allow when judged safe and to deny when judged high-risk. A call the server cannot reach a judgement on evaluates to ask, or for some causes to deny, for example when the organization is out of credits or has reached a spend limit.

                - `BetaManagedAgentsMemoryToolset20261030 object`

                  The memory toolset of an agent, with every default filled in.

                  - `type: "memory_toolset_20261030"`

                  - `configs: array of BetaManagedAgentsMemoryToolConfig`

                    The entries the request sent, in its order. Empty if it sent none.

                    - `type: BetaManagedAgentsMemoryToolName`

                      The same value as `name`.

                      - `"memory_list"`

                      - `"memory_read"`

                      - `"memory_search"`

                      - `"memory_write"`

                      - `"memory_str_replace"`

                      - `"memory_append"`

                      - `"memory_delete"`

                    - `enabled: boolean`

                    - `name: BetaManagedAgentsMemoryToolName`

                      Memory tool identifier. `memory_list`, `memory_read` and `memory_search` read. `memory_write`, `memory_str_replace`, `memory_append` and `memory_delete` write.

                    - `permission_policy: BetaManagedAgentsAlwaysAllowPolicy or BetaManagedAgentsAlwaysAskPolicy or BetaManagedAgentsAutoPolicy`

                      Permission policy for tool execution.

                      - `BetaManagedAgentsAlwaysAllowPolicy object`

                        Tool calls are automatically approved without user confirmation.

                      - `BetaManagedAgentsAlwaysAskPolicy object`

                        Tool calls require user confirmation before execution.

                      - `BetaManagedAgentsAutoPolicy object`

                        The server decides each tool call individually: it judges, from the tool, its input, and the session content so far, whether the call is safe to execute or high-risk, and evaluates it to allow when judged safe and to deny when judged high-risk. A call the server cannot reach a judgement on evaluates to ask, or for some causes to deny, for example when the organization is out of credits or has reached a spend limit.

                  - `default_config: BetaManagedAgentsAgentToolsetDefaultConfig`

                    Resolved default configuration for agent tools.

              - `version: number`

                Version of the agent the snapshot was taken from.

                format: int32

      - `name: string`

        Human-readable name of the agent.

      - `skills: array of BetaManagedAgentsSandboxSkill`

        Folders of skills available to the agent, with `{session_id}` filled in.

        - `BetaManagedAgentsSandboxPathSkill object`

          A folder in the session's sandbox that contains skills, as returned in API responses.

        - `BetaManagedAgentsS3MountSkill object`

          An S3 folder that contains skills, as returned in API responses.

      - `system: string or null`

        System prompt. Null if unset.

      - `tools: array of BetaManagedAgentsBedrockAgentTool`

        Tool configurations available to the agent.

        - `BetaManagedAgentsAgentToolset20260401 object`

        - `BetaManagedAgentsMCPToolset object`

        - `BetaManagedAgentsCustomTool object`

          A custom tool as returned in API responses.

        - `BetaManagedAgentsMemoryToolset20261030 object`

          The memory toolset of an agent, with every default filled in.

      - `version: number`

        Version of the agent the session was created from.

        format: int32

    - `budget: optional BetaManagedAgentsBudgetLimit or null`

      The session's budget after the update: the new budget when set or replaced, or null when the update removed it. Present only when the update changed the budget.

      - `type: "limit"`

      - `max_list_cost: BetaMonetaryAmount`

        Maximum list cost the session may accrue. List price is used regardless of any negotiated discount, so the cap fires at or before the actual charge.

        - `amount: string`

          Amount in minor units of the currency, as an integer decimal string with no leading zeros: "2500" is $25.00 and "50" is fifty cents. A string rather than a number so no float rounding is ever applied.

          maxLength: 19, pattern: ^(0|[1-9]\d*)$

        - `currency: BetaCurrency`

          Uppercase ISO-4217 currency code. `USD` is the only currency currently supported; the accepted set is closed and grows only when a new currency is priced.

    - `metadata: optional map[string]`

      The session's full metadata after the update, when this field has entries. If the field is absent or `{}`, the metadata did not change or was cleared. To get the metadata, read the session.

    - `title: optional string`

      The session's new title. Present only when the update changed it.

  - `BetaManagedAgentsSessionDeletedEvent object`

    Emitted when a session has been deleted. Terminates any active event stream — no further events will be emitted for this session.

    - `type: "session.deleted"`

    - `id: string`

      Unique identifier for this event.

    - `processed_at: string`

      Timestamp when the session was deleted.

      format: date-time

  - `BetaManagedAgentsSessionUsageEvent object`

    Periodic snapshot of the session's cumulative usage and tracked list cost.

    - `type: "session.usage"`

    - `id: string`

      Unique identifier for this event.

    - `processed_at: string`

      Timestamp when the snapshot was taken.

      format: date-time

    - `usage: BetaManagedAgentsSessionUsageSnapshot`

      The session's cumulative usage at the snapshot time.

      - `active_seconds: optional number`

        Cumulative time in seconds during which the session had at least one thread in running status. Overlapping activity from concurrent threads is counted once. This is the duration the session's runtime cost is priced on.

        format: double

      - `cache_creation: optional BetaManagedAgentsCacheCreationUsage`

        Tokens used to create prompt cache entries, broken down by cache TTL.

        - `ephemeral_1h_input_tokens: optional number`

          Tokens used to create 1-hour ephemeral cache entries.

          format: int64

        - `ephemeral_5m_input_tokens: optional number`

          Tokens used to create 5-minute ephemeral cache entries.

          format: int64

      - `cache_read_input_tokens: optional number`

        Total tokens read from prompt cache.

        format: int64

      - `input_tokens: optional number`

        Total input tokens consumed across all turns.

        format: int64

      - `list_cost: optional BetaMonetaryAmount`

        Cumulative list cost of the session across all turns, priced at public list rates.

      - `output_tokens: optional number`

        Total output tokens generated across all turns.

        format: int64

      - `server_tool_use: optional BetaManagedAgentsServerToolUsage`

        Cumulative server-executed tool usage across all turns.

        - `web_fetch_requests: optional number`

          Number of server-executed web fetch requests.

          format: int32

        - `web_search_requests: optional number`

          Number of server-executed web search requests.

          format: int32

    - `budget: optional BetaManagedAgentsBudgetLimit or null`

      The session's configured budget at the snapshot time, or null when the session has no budget.

  - `BetaManagedAgentsBedrockAgentMCPElicitationEvent object`

    An MCP server needs a person to act before it can finish a tool call, for example to sign in or give consent at a link. MCP calls this an elicitation. The person is the one who signed in through an identity provider and created the session: the `person_actor` in the session's `created_by`. The service sends this event only on a session that a person created and whose agent names a gateway that takes the person's token. On any other session, for example one whose `created_by` is a `role_actor`, a tool call whose MCP server asks ends with an error result.

    Show the request to the person, then send a `user.mcp_elicitation_response` event. Until then, or until a `user.interrupt` reaches the thread, the call waits. Such an interrupt ends the tool call with an error result, and the service applies no answer after it. The wait has no default answer and no time limit, but you can answer only while the session accepts events: a terminated or archived session accepts none. If the person needs a new link, send `accept`. A new link comes only if the MCP server asks again.

    Act on this event when it arrives. Do not wait for `session.status_idle`, which comes only when every thread is idle. The `session.thread_status_idle` event of the waiting thread has `stop_reason.type` `requires_action`, and its `stop_reason.event_ids` holds this event's id.

    - `type: "agent.mcp_elicitation"`

    - `id: string`

      Identifier for this event. A child thread's event has two copies, one in each stream, with the same id. A `user.mcp_elicitation_response` names it in `mcp_elicitation_id`.

      pattern: ^sevt_(local_)?01[1-9A-HJ-NP-Za-km-z]{22}$

    - `mcp_server_name: string`

      Name of the MCP server that asks. It is the same name as on the `agent.mcp_tool_use` event of the waiting call, and it names an entry of `mcp_servers` on the agent whose thread made the call.

    - `mcp_tool_use_id: string`

      The id of the `agent.mcp_tool_use` event of the waiting call. That event has the tool's name. If a child thread made the call, that event may be in the child thread's stream and not in the primary thread's stream. On the primary thread's copy of this event, `session_thread_id` names that thread.

      pattern: ^sevt_(local_)?01[1-9A-HJ-NP-Za-km-z]{22}$

    - `processed_at: string`

      Timestamp when this event was processed.

      format: date-time

    - `request: BetaManagedAgentsBedrockMCPElicitationRequest`

      What the MCP server asks the person to do.

      - `BetaManagedAgentsBedrockMCPElicitationURLRequest object`

        A link that the MCP server asks the person to open. The MCP server writes both the link and the message, and the service checks the form of the link and its host, not the page that it leads to. Every AWS account shares that host, so the host does not show who made the link or where it leads. Treat the link and the message as untrusted content from the MCP server. Show the person the whole link and which MCP server asks (`mcp_server_name` on the `agent.mcp_elicitation` event). Do not fetch or open the link until the person chooses to. Open it in a browser view that neither your application nor a model can read.

        - `type: "url"`

        - `message: string`

          Plain text from the MCP server, at most 10,000 characters. Empty when the MCP server gave none. The service takes the link out of this text: a word that holds the link's host reads `[link removed]`, and the whole text reads `[link removed]` when another word holds a part of the link that can be secret. Show it as plain text. Do not turn any address in it into a clickable link.

        - `url: string or null`

          The link, an `https` address of at most 8,192 bytes on the host `bedrock-agentcore.{region}.amazonaws.com`, where `{region}` is the AWS Region in the gateway's `gateway_arn`, with no port, user name or password. Only the person who created the session can read it. Every other caller gets null: to get the link, your application must read this event while signed in as that person.

    - `session_thread_id: string or null`

      The id of the child thread that made the call. It has a value only on the copy of this event in the primary thread's stream. Null on the child thread's own stream, and when the primary thread made the call. Both copies have the same `id`, so answer once.

      pattern: ^sthr_(local_)?01[1-9A-HJ-NP-Za-km-z]{22}$

  - `BetaManagedAgentsBedrockUserMCPElicitationResponseEvent object`

    An answer to an `agent.mcp_elicitation`, as the service returns it. The event list holds only the answer that the service applied. The response to your send-events request holds this event for every answer, even for an answer that the service did not apply.

    - `type: "user.mcp_elicitation_response"`

    - `id: string`

      Unique identifier for this event.

      pattern: ^sevt_(local_)?01[1-9A-HJ-NP-Za-km-z]{22}$

    - `mcp_elicitation_id: string`

      The id of the `agent.mcp_elicitation` event that this answers.

      pattern: ^sevt_(local_)?01[1-9A-HJ-NP-Za-km-z]{22}$

    - `processed_at: string or null`

      Timestamp when the service applied the answer. Null until then, so it is always null in the response to your send-events request.

      format: date-time

    - `response: BetaManagedAgentsBedrockMCPElicitationResponse`

      The answer. More types can be added: if you read a type that you do not recognize, treat the elicitation as answered.

      - `BetaManagedAgentsBedrockMCPElicitationAccept object`

        Send this in any of three cases: your application has completed the consent (see the parameters of `user.mcp_elicitation_response`), the person has already given the same consent at a different link, or the person needs a new link. The service then makes the tool call again with the same input, and writes no second `agent.mcp_tool_use` event. If the tool is by then removed or disabled, or the `mcp_servers` entry of that name has changed, the service does not make the call, and the tool call ends with an error result. If the first call already changed something, that change can happen twice. `accept` does not show that the consent succeeded: only the MCP server knows that, and it can ask again with a new `agent.mcp_elicitation`.

        - `type: "accept"`

      - `BetaManagedAgentsBedrockMCPElicitationDecline object`

        The person said no. The tool call ends with an error result.

        - `type: "decline"`

      - `BetaManagedAgentsBedrockMCPElicitationCancel object`

        The person left without choosing. The tool call ends with an error result.

        - `type: "cancel"`

    - `sent_by: BetaManagedAgentsCallerIdentity or null`

      The caller that sent this event. Null when no sender was recorded.

    - `session_thread_id: string or null`

      The id of the child thread that waited. Null if the primary thread made the call. It can also be null in the response to your send-events request, for an answer that the service did not apply. This event is in the primary thread's stream.

      pattern: ^sthr_(local_)?01[1-9A-HJ-NP-Za-km-z]{22}$

  - `BetaManagedAgentsSpanModelRequestStartEvent object`

    Emitted when a model request is initiated by the agent.

    - `type: "span.model_request_start"`

    - `id: string`

      Unique identifier for this event.

    - `processed_at: string`

      Timestamp when the model request started.

      format: date-time

  - `BetaManagedAgentsSpanModelRequestEndEvent object`

    Emitted when a model request completes.

    - `type: "span.model_request_end"`

    - `id: string`

      Unique identifier for this event.

    - `is_error: boolean or null`

      Whether the model request resulted in an error.

    - `model_request_start_id: string`

      The id of the corresponding `span.model_request_start` event.

    - `model_usage: BetaManagedAgentsSpanModelUsage`

      Token usage for this model request.

      - `cache_creation_input_tokens: number`

        Tokens used to create prompt cache in this request.

        format: int32

      - `cache_read_input_tokens: number`

        Tokens read from prompt cache in this request.

        format: int32

      - `input_tokens: number`

        Input tokens consumed by this request.

        format: int32

      - `output_tokens: number`

        Output tokens generated by this request.

        format: int32

      - `speed: optional "standard" or "fast" or null`

        Inference speed tier this request actually ran at. Mirrors `usage.speed` on /v1/messages. Only present when the fast-mode beta is active.

        - `"standard"`

        - `"fast"`

    - `processed_at: string`

      Timestamp when the model request completed.

      format: date-time

  - `BetaManagedAgentsSpanOutcomeEvaluationStartEvent object`

    Emitted when an outcome evaluation cycle begins.

    - `type: "span.outcome_evaluation_start"`

    - `id: string`

      Unique identifier for this event.

    - `iteration: number`

      0-indexed revision cycle. 0 is the first evaluation; 1 is the re-evaluation after the first revision; etc.

      format: int32

    - `outcome_id: string`

      The `outc_` ID of the outcome being evaluated.

    - `processed_at: string`

      Timestamp when outcome evaluation started.

      format: date-time

  - `BetaManagedAgentsSpanOutcomeEvaluationOngoingEvent object`

    Periodic heartbeat emitted while an outcome evaluation cycle is in progress. Distinguishes 'evaluation is actively running' from 'evaluation is stuck' between the corresponding `span.outcome_evaluation_start` and `span.outcome_evaluation_end` events.

    - `type: "span.outcome_evaluation_ongoing"`

    - `id: string`

      Unique identifier for this event.

    - `iteration: number`

      0-indexed revision cycle, matching the corresponding `span.outcome_evaluation_start`.

      format: int32

    - `outcome_id: string`

      The `outc_` ID of the outcome being evaluated.

    - `processed_at: string`

      Timestamp when this heartbeat was emitted.

      format: date-time

  - `BetaManagedAgentsSpanOutcomeEvaluationEndEvent object`

    Emitted when an outcome evaluation cycle completes. Carries the verdict and aggregate token usage. A verdict of `needs_revision` means another evaluation cycle follows; `satisfied`, `max_iterations_reached`, `failed`, or `interrupted` are terminal — no further evaluation cycles follow.

    - `type: "span.outcome_evaluation_end"`

    - `id: string`

      Unique identifier for this event.

    - `explanation: string`

      Human-readable explanation of the verdict. For `needs_revision`, describes which criteria failed and why.

    - `iteration: number`

      0-indexed revision cycle, matching the corresponding `span.outcome_evaluation_start`.

      format: int32

    - `outcome_evaluation_start_id: string`

      The id of the corresponding `span.outcome_evaluation_start` event.

    - `outcome_id: string`

      The `outc_` ID of the outcome being evaluated.

    - `processed_at: string`

      Timestamp when outcome evaluation ended.

      format: date-time

    - `result: string`

      Evaluation verdict. 'satisfied': criteria met, session goes idle. 'needs_revision': criteria not met, another revision cycle follows. 'max_iterations_reached': evaluation budget exhausted with criteria still unmet — one final acknowledgment turn follows before the session goes idle, but no further evaluation runs. 'failed': grader determined the rubric does not apply to the deliverables. 'interrupted': user sent an interrupt while evaluation was in progress.

    - `usage: BetaManagedAgentsSpanModelUsage`

      Aggregate token usage for this evaluation cycle. Sums across all grader model requests within the cycle.

- `next_page: optional string`

  Opaque cursor for the next page. Omitted when there are no more results.

  pattern: ^page_[A-Za-z0-9_-]+$

## Example

```bash
curl https://bedrock.$AWS_REGION.amazonaws.com/anthropic/v1/sessions/$SESSION_ID/threads/$THREAD_ID/events \
    -H 'anthropic-version: 2026-10-21' \
    -H 'anthropic-beta: managed-agents-2026-04-01' \
    --aws-sigv4 "aws:amz:$AWS_REGION:bedrock" \
    --user "$AWS_ACCESS_KEY_ID:$AWS_SECRET_ACCESS_KEY" \
    -H "x-amz-security-token: $AWS_SESSION_TOKEN"
```

### Response (200)

```json
{
  "data": [
    {
      "id": "sevt_011CZkZGPp1iBcp4kaQSihUm",
      "content": [
        {
          "text": "Summarize claim 2291.",
          "type": "text"
        }
      ],
      "sent_by": {
        "arn": "arn:aws:iam::111122223333:role/ExampleRole",
        "role_id": "AROAEXAMPLEID",
        "type": "role_actor"
      },
      "type": "user.message",
      "processed_at": "2026-03-15T10:00:00Z"
    }
  ],
  "next_page": "page_N"
}
```