---
title: List Session Thread Events
url: https://platform.claude.com/docs/en/api/beta/sessions/threads/events/list
---

# List Session Thread Events

See the [Amazon Bedrock version](/docs/en/api/http/beta/bedrock/sessions/threads/events/list.md) of this page.

**GET** `/v1/sessions/{session_id}/threads/{thread_id}/events`

List Session Thread Events

## Path parameters

- `session_id: string`

- `thread_id: string`

## Query parameters

- `limit: optional number`

  format: int32, maximum: 1000

- `page: optional string`

## Headers

- `"anthropic-version": optional string`

  The version of the Claude API you want to use.

  Read more about versioning and our version history [here](https://platform.claude.com/docs/en/api/versioning?sdk=http).

- `"anthropic-beta": optional array of AnthropicBeta`

  This endpoint is in beta: requests must send `managed-agents-2026-04-01` in this header.

  - `string`

  - `"computer-use-2024-10-22"`

  - `"computer-use-2025-01-24"`

  - `"output-128k-2025-02-19"`

  - `"mcp-client-2025-04-04"`

  - `"mcp-client-2025-11-20"`

  - `"dev-full-thinking-2025-05-14"`

  - `"interleaved-thinking-2025-05-14"`

  - `"code-execution-2025-05-22"`

  - `"context-1m-2025-08-07"`

  - `"context-management-2025-06-27"`

  - `"model-context-window-exceeded-2025-08-26"`

  - `"fast-mode-2026-02-01"`

  - `"output-300k-2026-03-24"`

  - `"user-profiles-2026-03-24"`

  - `"user-profiles-2026-08-18"`

  - `"user-profiles-2026-09-04"`

  - `"advisor-tool-2026-03-01"`

  - `"managed-agents-2026-04-01"`

  - `"dreaming-2026-04-21"`

  - `"thinking-token-count-2026-05-13"`

  - `"server-side-fallback-2026-06-01"`

  - `"server-side-fallback-2026-07-01"`

  - `"fallback-credit-2026-06-01"`

  - `"fallback-credit-2026-07-01"`

  - `"agent-memory-2026-07-22"`

  - `"mid-conversation-tool-changes-2026-07-01"`

  - `"compact-2026-01-12"`

  - `"computer-use-2025-11-24"`

  - `"mcp-tunnels-2026-06-22"`

  - `"structured-outputs-2025-11-13"`

  - `"task-budgets-2026-03-13"`

  - `"thinking-display-updates-2026-08-18"`

  - `"mid-conversation-output-config-2026-07-01"`

  - `"thinking-binding-controls-2026-08-01"`

  - `"mid-conversation-system-clear-at-2026-08-21"`

  - `"compact-2026-09-04"`

  - `"inline-tools-2026-09-15"`

  - `"mcp-client-2026-09-15"`

  - `"ce-plugins-2026-09-01"`

  - `"spend-limit-reads-2026-09-26"`

  - `"telemetry-destinations-2026-08-11"`

  - `"webhooks-2026-10-07"`

  - `"admin-user-sign-out-2026-10-08"`

  - `"message-threads-2026-08-12"`

  - `"analytics-usage-cost-2026-08-24"`

  - `"experimental-claude-tag-2026-10-21"`

  - `"admin-ip-allowlist-2026-10-22"`

  - `"ce-claude-code-managed-settings-2026-10-06"`

  - `"ce-connectors-2026-09-16"`

  - `"ce-project-tags-2026-10-09"`

  - `"efs-2026-10-01"`

  - `"google-managed-data-controls-2026-09-01"`

  - `"mcp-client-2026-11-21"`

  - `"platform-efs-attestation-2026-11-05"`

  - `"resumption-2026-10-08"`

  - `"thinking-display-titles-2026-12-01"`

  - `"user-profiles-billing-2026-10-01"`

- `"anthropic-workspace-id": optional string`

  Optional header to select the Workspace for this request. The value is a Workspace ID (for example, `wrkspc_011CZkZaBF1tNoB5wlCeusgy`).

  Only needed for credentials that can act on more than one Workspace. A credential that belongs to a specific Workspace may omit it; if sent, it must match that Workspace.

## Returns

- `data: optional array of BetaManagedAgentsSessionEvent`

  Events for the thread, ordered by `processed_at`.

  - `BetaManagedAgentsUserMessageEvent object`

    A user message event in the session conversation.

    - `type: "user.message"`

    - `id: string`

      Unique identifier for this event.

    - `content: array of BetaManagedAgentsTextBlock or BetaManagedAgentsImageBlock or BetaManagedAgentsDocumentBlock or BetaManagedAgentsRedactedBlock`

      Array of content blocks comprising the user message.

      - `BetaManagedAgentsTextBlock object`

        Regular text content.

        - `type: "text"`

        - `text: string`

          The text content.

          minLength: 1

      - `BetaManagedAgentsImageBlock object`

        Image content specified directly as base64 data or as a reference via a URL.

        - `type: "image"`

        - `source: BetaManagedAgentsBase64ImageSource or BetaManagedAgentsURLImageSource or BetaManagedAgentsFileImageSource`

          The source of the image data.

          - `BetaManagedAgentsBase64ImageSource object`

            Base64-encoded image data.

            - `type: "base64"`

            - `data: string`

              Base64-encoded image data.

              minLength: 1

            - `media_type: string`

              MIME type of the image (e.g., "image/png", "image/jpeg", "image/gif", "image/webp").

              minLength: 1

          - `BetaManagedAgentsURLImageSource object`

            Image referenced by URL.

            - `type: "url"`

            - `url: string`

              URL of the image to fetch.

              minLength: 1

          - `BetaManagedAgentsFileImageSource object`

            Image referenced by file ID.

            - `type: "file"`

            - `file_id: string`

              ID of a previously uploaded file.

              minLength: 1

      - `BetaManagedAgentsDocumentBlock object`

        Document content, either specified directly as base64 data, as text, or as a reference via a URL.

        - `type: "document"`

        - `source: BetaManagedAgentsBase64DocumentSource or BetaManagedAgentsPlainTextDocumentSource or BetaManagedAgentsURLDocumentSource or BetaManagedAgentsFileDocumentSource`

          The source of the document data.

          - `BetaManagedAgentsBase64DocumentSource object`

            Base64-encoded document data.

            - `type: "base64"`

            - `data: string`

              Base64-encoded document data.

              minLength: 1

            - `media_type: string`

              MIME type of the document (e.g., "application/pdf").

              minLength: 1

          - `BetaManagedAgentsPlainTextDocumentSource object`

            Plain text document content.

            - `type: "text"`

            - `data: string`

              The plain text content.

              minLength: 1

            - `media_type: "text/plain"`

              MIME type of the text content. Must be "text/plain".

          - `BetaManagedAgentsURLDocumentSource object`

            Document referenced by URL.

            - `type: "url"`

            - `url: string`

              URL of the document to fetch.

              minLength: 1

          - `BetaManagedAgentsFileDocumentSource object`

            Document referenced by file ID.

            - `type: "file"`

            - `file_id: string`

              ID of a previously uploaded file.

              minLength: 1

        - `context: optional string or null`

          Additional context about the document for the model.

        - `title: optional string or null`

          The title of the document.

      - `BetaManagedAgentsRedactedBlock object`

        Placeholder for content withheld by Anthropic model policy.

        - `type: "redacted"`

    - `processed_at: optional string or null`

      Timestamp when the agent finished processing this message.

      format: date-time

  - `BetaManagedAgentsUserInterruptEvent object`

    An interrupt event that pauses agent execution and returns control to the user.

    - `type: "user.interrupt"`

    - `id: string`

      Unique identifier for this event.

    - `processed_at: optional string or null`

      Timestamp when the interrupt was processed.

      format: date-time

    - `session_thread_id: optional string or null`

      If absent, interrupts every non-archived thread in a multiagent session (or the primary alone in a single-agent session). If present, interrupts only the named thread.

  - `BetaManagedAgentsUserToolConfirmationEvent object`

    A tool confirmation event that approves or denies a pending tool execution.

    - `type: "user.tool_confirmation"`

    - `id: string`

      Unique identifier for this event.

    - `result: "allow" or "deny"`

      The confirmation result: 'allow' or 'deny'.

      - `"allow"`

      - `"deny"`

    - `tool_use_id: string`

      The id of the `agent.tool_use`, `agent.mcp_tool_use` or `agent.custom_tool_use` event this confirmation answers. That event has `evaluated_permission` `ask`. A `session.status_idle` [event's](https://platform.claude.com/docs/en/api/beta/sessions/events/list?sdk=http#beta_managed_agents_session_requires_action.event_ids) `stop_reason.event_ids` field can also list the id, but that event can come much later, or never.

    - `deny_message: optional string or null`

      Optional message providing context for a 'deny' decision. Only allowed when result is 'deny'.

      maxLength: 10000

    - `processed_at: optional string or null`

      Timestamp when the confirmation was processed.

      format: date-time

    - `session_thread_id: optional string or null`

      Set by the server to the subagent thread this confirmation was routed to. Omitted when it was routed to the primary thread.

  - `BetaManagedAgentsUserCustomToolResultEvent object`

    Event sent by the client providing the result of a custom tool execution.

    - `type: "user.custom_tool_result"`

    - `id: string`

      Unique identifier for this event.

    - `custom_tool_use_id: string`

      The id of the `agent.custom_tool_use` event this result corresponds to. A `session.status_idle` [event's](https://platform.claude.com/docs/en/api/beta/sessions/events/list?sdk=http#beta_managed_agents_session_requires_action.event_ids) `stop_reason.event_ids` field can also list the id, but that event can come much later, or never.

    - `content: optional array of BetaManagedAgentsTextBlock or BetaManagedAgentsImageBlock or BetaManagedAgentsDocumentBlock or BetaManagedAgentsSearchResultBlock`

      The result content returned by the tool.

      - `BetaManagedAgentsTextBlock object`

        Regular text content.

      - `BetaManagedAgentsImageBlock object`

        Image content specified directly as base64 data or as a reference via a URL.

      - `BetaManagedAgentsDocumentBlock object`

        Document content, either specified directly as base64 data, as text, or as a reference via a URL.

      - `BetaManagedAgentsSearchResultBlock object`

        A block containing a web search result.

        - `type: "search_result"`

        - `citations: BetaManagedAgentsSearchResultCitations`

          Citation settings for this search result.

          - `enabled: boolean`

            Whether citations are enabled for this search result.

        - `content: array of BetaManagedAgentsSearchResultContent`

          Array of text content blocks from the search result.

          - `type: "text"`

          - `text: string`

            The text content.

            minLength: 1

        - `source: string`

          The URL source of the search result.

          minLength: 1

        - `title: string`

          The title of the search result.

          minLength: 1

    - `is_error: optional boolean or null`

      Whether the tool execution resulted in an error.

    - `processed_at: optional string or null`

      Timestamp when this result was processed.

      format: date-time

    - `session_thread_id: optional string or null`

      Set by the server to the subagent thread this result was routed to. Omitted when it was routed to the primary thread.

  - `BetaManagedAgentsAgentCustomToolUseEvent object`

    Event emitted when the agent calls a custom tool. When `evaluated_permission` is present, act on it as soon as this event arrives, without waiting for `session.status_idle`: on `allow`, run the tool and send `user.custom_tool_result`; on `ask`, send `user.tool_confirmation`; on `deny`, do not run the tool. The session stays `running` while it has other work to do, so an idle event for this call can come much later, or never. When `evaluated_permission` is absent, no decision is shown and the server may have refused the call: run it only once a `session.status_idle` lists its id in `stop_reason.event_ids`, even if that takes a long time or never happens. In either case, the server can close a call before the client answers it, for example at an interrupt: a result for this event's id that the client did not send then appears on the thread that made the call. The call is then over: do not start the tool, stop it if it is running, and send nothing more for this id.

    - `type: "agent.custom_tool_use"`

    - `id: string`

      Unique identifier for this event.

    - `input: map[unknown]`

      Input parameters for the tool call.

    - `name: string`

      Name of the custom tool being called.

    - `processed_at: string`

      Timestamp when this tool use was processed.

      format: date-time

    - `evaluated_permission: optional BetaManagedAgentsAgentEvaluatedPermission`

      The server's permission decision for this call. allow: the call waits for the client to run the tool and send `user.custom_tool_result`. ask: the call waits for a `user.tool_confirmation` naming this event's id; if the client allows the call, it then runs the tool and sends `user.custom_tool_result` for the same id, and no new `agent.custom_tool_use` event comes for it. deny: the call is not for the client to run; the server closes it with an error result itself, and any result the client sends for this id has no effect. Can be absent, for example on events recorded before custom tools carried a permission policy. An absent value is not a decision, and the server may have refused the call: run such a call only once a `session.status_idle` lists its id in `stop_reason.event_ids`. If `evaluated_permission` is present, do not wait for an idle event.

      - `"allow"`

      - `"ask"`

      - `"deny"`

    - `evaluation: optional BetaManagedAgentsAgentToolEvaluation`

      Which resolved permission_policy produced evaluated_permission: always_allow, always_ask, or auto (with the server's per-invocation judgement). Absent when evaluated_permission is absent, and when the server refused the call before any policy applied (for example, the tool was removed from the session); such a refusal has evaluated_permission deny.

      - `BetaManagedAgentsAgentToolEvaluationAlwaysAllow object`

        The resolved permission_policy was always_allow; accompanies evaluated_permission "allow".

        - `type: "always_allow"`

      - `BetaManagedAgentsAgentToolEvaluationAlwaysAsk object`

        The resolved permission_policy was always_ask; accompanies evaluated_permission "ask".

        - `type: "always_ask"`

      - `BetaManagedAgentsAgentToolEvaluationAuto object`

        The resolved permission_policy was auto: the server judged this invocation individually.

        - `type: "auto"`

        - `evaluated_permission: BetaManagedAgentsAgentAutoEvaluatedPermission`

          The server's judgement for this invocation.

          - `BetaManagedAgentsAgentAutoEvaluatedPermissionAllow object`

            The server judged the invocation safe to execute without client approval.

            - `type: "allow"`

          - `BetaManagedAgentsAgentAutoEvaluatedPermissionAsk object`

            The server reached no judgement; the invocation is held for client approval.

            - `type: "ask"`

            - `reason_code: string`

              The judgement's grounds in registry-bound terms, for client branching and audit rather than end-user display. Open registry; currently "indeterminate" (no judgement was reached). Clients must tolerate values outside this set.

              maxLength: 64

          - `BetaManagedAgentsAgentAutoEvaluatedPermissionDeny object`

            The server judged the invocation high-risk, or reached no judgement and did not hold it for client approval (for example, because the organization is out of credits or has reached a spend limit): it is not executed, and an error tool result is appended in its place.

            - `type: "deny"`

            - `reason_code: string`

              The judgement's grounds in registry-bound terms. Open registry; currently "high_risk" (judged high-risk; the call does not run) and "indeterminate" (no judgement was reached; the call does not run). Clients must tolerate values outside this set.

              maxLength: 64

    - `session_thread_id: optional string or null`

      When set, this event was cross-posted from a subagent's thread to surface its custom tool use on the primary thread's stream. Empty on the thread's own events. Informational only: the server routes the matching `user.custom_tool_result` by `custom_tool_use_id`, so clients do not send it back.

  - `BetaManagedAgentsAgentMessageEvent object`

    An agent response event in the session conversation.

    - `type: "agent.message"`

    - `id: string`

      Unique identifier for this event.

    - `content: array of BetaManagedAgentsTextBlock or BetaManagedAgentsRedactedBlock`

      Array of text blocks comprising the agent response.

      - `BetaManagedAgentsTextBlock object`

        Regular text content.

      - `BetaManagedAgentsRedactedBlock object`

        Placeholder for content withheld by Anthropic model policy.

    - `processed_at: string`

      Timestamp when this response was generated.

      format: date-time

  - `BetaManagedAgentsAgentThinkingEvent object`

    Indicates the agent is making forward progress via extended thinking. A progress signal, not a content carrier.

    - `type: "agent.thinking"`

    - `id: string`

      Unique identifier for this event.

    - `processed_at: string`

      Timestamp when this thinking was produced.

      format: date-time

  - `BetaManagedAgentsAgentMCPToolUseEvent object`

    Event emitted when the agent invokes a tool provided by an MCP server.

    - `type: "agent.mcp_tool_use"`

    - `id: string`

      Unique identifier for this event.

    - `input: map[unknown]`

      Input parameters for the tool call.

    - `mcp_server_name: string`

      Name of the MCP server providing the tool.

    - `name: string`

      Name of the MCP tool being used.

    - `processed_at: string`

      Timestamp when this event was processed.

      format: date-time

    - `evaluated_permission: optional BetaManagedAgentsAgentEvaluatedPermission`

      The evaluated permission policy for this tool invocation.

    - `evaluation: optional BetaManagedAgentsAgentToolEvaluation`

      Which resolved permission_policy produced evaluated_permission: always_allow, always_ask, or auto (with the server's per-invocation judgement). Absent only when the server refused the call before any policy applied (for example, the named tool is not enabled in the session); such a refusal has evaluated_permission deny. An event recorded before this field existed reads as the arm its evaluated_permission implies (always_allow for allow, always_ask for ask).

    - `session_thread_id: optional string or null`

      When set, this event was cross-posted from a subagent's thread to surface its permission request on the primary thread's stream. Empty on the thread's own events. Informational only: the server routes the matching `user.tool_confirmation` by `tool_use_id`, so clients do not send it back.

  - `BetaManagedAgentsAgentMCPToolResultEvent object`

    Event representing the result of an MCP tool execution.

    - `type: "agent.mcp_tool_result"`

    - `id: string`

      Unique identifier for this event.

    - `mcp_tool_use_id: string`

      The id of the `agent.mcp_tool_use` event this result corresponds to.

    - `processed_at: string`

      Timestamp when this event was processed.

      format: date-time

    - `content: optional array of BetaManagedAgentsTextBlock or BetaManagedAgentsImageBlock or BetaManagedAgentsDocumentBlock or BetaManagedAgentsSearchResultBlock`

      The result content returned by the tool.

      - `BetaManagedAgentsTextBlock object`

        Regular text content.

      - `BetaManagedAgentsImageBlock object`

        Image content specified directly as base64 data or as a reference via a URL.

      - `BetaManagedAgentsDocumentBlock object`

        Document content, either specified directly as base64 data, as text, or as a reference via a URL.

      - `BetaManagedAgentsSearchResultBlock object`

        A block containing a web search result.

    - `is_error: optional boolean or null`

      Whether the tool execution resulted in an error.

  - `BetaManagedAgentsAgentToolUseEvent object`

    Event emitted when the agent invokes a built-in agent tool.

    - `type: "agent.tool_use"`

    - `id: string`

      Unique identifier for this event.

    - `input: map[unknown]`

      Input parameters for the tool call.

    - `name: string`

      Name of the agent tool being used.

    - `processed_at: string`

      Timestamp when this event was processed.

      format: date-time

    - `evaluated_permission: optional BetaManagedAgentsAgentEvaluatedPermission`

      The evaluated permission policy for this tool invocation.

    - `evaluation: optional BetaManagedAgentsAgentToolEvaluation`

      Which resolved permission_policy produced evaluated_permission: always_allow, always_ask, or auto (with the server's per-invocation judgement). Absent only when the server refused the call before any policy applied (for example, the named tool is not enabled in the session); such a refusal has evaluated_permission deny. An event recorded before this field existed reads as the arm its evaluated_permission implies (always_allow for allow, always_ask for ask).

    - `session_thread_id: optional string or null`

      When set, this event was cross-posted from a subagent's thread to surface its permission request on the primary thread's stream. Empty on the thread's own events. Informational only: the server routes the matching `user.tool_confirmation` or `user.tool_result` by `tool_use_id`, so clients do not send it back.

  - `BetaManagedAgentsAgentToolResultEvent object`

    Event representing the result of an agent tool execution.

    - `type: "agent.tool_result"`

    - `id: string`

      Unique identifier for this event.

    - `processed_at: string`

      Timestamp when this event was processed.

      format: date-time

    - `tool_use_id: string`

      The id of the `agent.tool_use` event this result corresponds to.

    - `content: optional array of BetaManagedAgentsTextBlock or BetaManagedAgentsImageBlock or BetaManagedAgentsDocumentBlock or BetaManagedAgentsSearchResultBlock`

      The result content returned by the tool.

      - `BetaManagedAgentsTextBlock object`

        Regular text content.

      - `BetaManagedAgentsImageBlock object`

        Image content specified directly as base64 data or as a reference via a URL.

      - `BetaManagedAgentsDocumentBlock object`

        Document content, either specified directly as base64 data, as text, or as a reference via a URL.

      - `BetaManagedAgentsSearchResultBlock object`

        A block containing a web search result.

    - `is_error: optional boolean or null`

      Whether the tool execution resulted in an error.

  - `BetaManagedAgentsAgentThreadMessageReceivedEvent object`

    Delivery event written to the target thread's input stream when an agent-to-agent message arrives.

    - `type: "agent.thread_message_received"`

    - `id: string`

      Unique identifier for this event.

    - `content: array of BetaManagedAgentsTextBlock or BetaManagedAgentsImageBlock or BetaManagedAgentsDocumentBlock or BetaManagedAgentsRedactedBlock`

      Message content blocks.

      - `BetaManagedAgentsTextBlock object`

        Regular text content.

      - `BetaManagedAgentsImageBlock object`

        Image content specified directly as base64 data or as a reference via a URL.

      - `BetaManagedAgentsDocumentBlock object`

        Document content, either specified directly as base64 data, as text, or as a reference via a URL.

      - `BetaManagedAgentsRedactedBlock object`

        Placeholder for content withheld by Anthropic model policy.

    - `from_session_thread_id: string`

      Public `sthr_` ID of the thread that sent the message.

    - `processed_at: string`

      Timestamp when the message was received.

      format: date-time

    - `from_agent_name: optional string or null`

      Name of the callable agent this message came from. Absent when received from the primary agent.

  - `BetaManagedAgentsAgentThreadMessageSentEvent object`

    Observability event emitted to the sender's output stream when an agent-to-agent message is sent.

    - `type: "agent.thread_message_sent"`

    - `id: string`

      Unique identifier for this event.

    - `content: array of BetaManagedAgentsTextBlock or BetaManagedAgentsImageBlock or BetaManagedAgentsDocumentBlock or BetaManagedAgentsRedactedBlock`

      Message content blocks.

      - `BetaManagedAgentsTextBlock object`

        Regular text content.

      - `BetaManagedAgentsImageBlock object`

        Image content specified directly as base64 data or as a reference via a URL.

      - `BetaManagedAgentsDocumentBlock object`

        Document content, either specified directly as base64 data, as text, or as a reference via a URL.

      - `BetaManagedAgentsRedactedBlock object`

        Placeholder for content withheld by Anthropic model policy.

    - `processed_at: string`

      Timestamp when the message was sent.

      format: date-time

    - `to_session_thread_id: string`

      Public `sthr_` ID of the thread the message was sent to.

    - `to_agent_name: optional string or null`

      Name of the callable agent this message was sent to. Absent when sent to the primary agent.

  - `BetaManagedAgentsAgentThreadContextCompactedEvent object`

    Indicates that context compaction (summarization) occurred during the session.

    - `type: "agent.thread_context_compacted"`

    - `id: string`

      Unique identifier for this event.

    - `processed_at: string`

      Timestamp when compaction was processed.

      format: date-time

  - `BetaManagedAgentsSessionErrorEvent object`

    An error event indicating a problem occurred during session execution.

    - `type: "session.error"`

    - `id: string`

      Unique identifier for this event.

    - `error: BetaManagedAgentsUnknownErrorObject or BetaManagedAgentsModelOverloadedErrorObject or BetaManagedAgentsModelRateLimitedErrorObject or 17 more`

      - `BetaManagedAgentsUnknownErrorObject object`

        An unknown or unexpected error occurred during session execution. A fallback variant; clients that don't recognize a new error code can match on `retry_status` and `message` alone.

        - `type: "unknown_error"`

        - `message: string`

          Human-readable error description.

        - `retry_status: BetaManagedAgentsRetryStatusRetrying or BetaManagedAgentsRetryStatusExhausted or BetaManagedAgentsRetryStatusTerminal`

          What the client should do next.

          - `BetaManagedAgentsRetryStatusRetrying object`

            The server is retrying automatically. Client should wait; the same error type may fire again as retrying, then once as exhausted when the retry budget runs out.

            - `type: "retrying"`

          - `BetaManagedAgentsRetryStatusExhausted object`

            This turn is dead and the session returns to idle. Client may send a new prompt. User messages that the agent has not yet read stay queued for a later turn. If the session has `async_tools` enabled, it can stay `running` with no time limit. The client can send a new prompt before it goes idle, which can end open tool calls. It can also go idle with `requires_action` if a tool call still waits on the client.

            - `type: "exhausted"`

          - `BetaManagedAgentsRetryStatusTerminal object`

            The session encountered a terminal error and will transition to `terminated` state.

            - `type: "terminal"`

      - `BetaManagedAgentsModelOverloadedErrorObject object`

        The model is currently overloaded. Emitted after automatic retries are exhausted.

        - `type: "model_overloaded_error"`

        - `message: string`

          Human-readable error description.

        - `retry_status: BetaManagedAgentsRetryStatusRetrying or BetaManagedAgentsRetryStatusExhausted or BetaManagedAgentsRetryStatusTerminal`

          What the client should do next.

          - `BetaManagedAgentsRetryStatusRetrying object`

            The server is retrying automatically. Client should wait; the same error type may fire again as retrying, then once as exhausted when the retry budget runs out.

          - `BetaManagedAgentsRetryStatusExhausted object`

            This turn is dead and the session returns to idle. Client may send a new prompt. User messages that the agent has not yet read stay queued for a later turn. If the session has `async_tools` enabled, it can stay `running` with no time limit. The client can send a new prompt before it goes idle, which can end open tool calls. It can also go idle with `requires_action` if a tool call still waits on the client.

          - `BetaManagedAgentsRetryStatusTerminal object`

            The session encountered a terminal error and will transition to `terminated` state.

      - `BetaManagedAgentsModelRateLimitedErrorObject object`

        The model request was rate-limited.

        - `type: "model_rate_limited_error"`

        - `message: string`

          Human-readable error description.

        - `retry_status: BetaManagedAgentsRetryStatusRetrying or BetaManagedAgentsRetryStatusExhausted or BetaManagedAgentsRetryStatusTerminal`

          What the client should do next.

          - `BetaManagedAgentsRetryStatusRetrying object`

            The server is retrying automatically. Client should wait; the same error type may fire again as retrying, then once as exhausted when the retry budget runs out.

          - `BetaManagedAgentsRetryStatusExhausted object`

            This turn is dead and the session returns to idle. Client may send a new prompt. User messages that the agent has not yet read stay queued for a later turn. If the session has `async_tools` enabled, it can stay `running` with no time limit. The client can send a new prompt before it goes idle, which can end open tool calls. It can also go idle with `requires_action` if a tool call still waits on the client.

          - `BetaManagedAgentsRetryStatusTerminal object`

            The session encountered a terminal error and will transition to `terminated` state.

      - `BetaManagedAgentsModelRequestFailedErrorObject object`

        A model request failed for a reason other than overload or rate-limiting.

        - `type: "model_request_failed_error"`

        - `message: string`

          Human-readable error description.

        - `retry_status: BetaManagedAgentsRetryStatusRetrying or BetaManagedAgentsRetryStatusExhausted or BetaManagedAgentsRetryStatusTerminal`

          What the client should do next.

          - `BetaManagedAgentsRetryStatusRetrying object`

            The server is retrying automatically. Client should wait; the same error type may fire again as retrying, then once as exhausted when the retry budget runs out.

          - `BetaManagedAgentsRetryStatusExhausted object`

            This turn is dead and the session returns to idle. Client may send a new prompt. User messages that the agent has not yet read stay queued for a later turn. If the session has `async_tools` enabled, it can stay `running` with no time limit. The client can send a new prompt before it goes idle, which can end open tool calls. It can also go idle with `requires_action` if a tool call still waits on the client.

          - `BetaManagedAgentsRetryStatusTerminal object`

            The session encountered a terminal error and will transition to `terminated` state.

      - `BetaManagedAgentsMCPConnectionFailedErrorObject object`

        Failed to connect to an MCP server.

        - `type: "mcp_connection_failed_error"`

        - `mcp_server_name: string`

          Name of the MCP server that failed to connect.

        - `message: string`

          Human-readable error description.

        - `retry_status: BetaManagedAgentsRetryStatusRetrying or BetaManagedAgentsRetryStatusExhausted or BetaManagedAgentsRetryStatusTerminal`

          What the client should do next.

          - `BetaManagedAgentsRetryStatusRetrying object`

            The server is retrying automatically. Client should wait; the same error type may fire again as retrying, then once as exhausted when the retry budget runs out.

          - `BetaManagedAgentsRetryStatusExhausted object`

            This turn is dead and the session returns to idle. Client may send a new prompt. User messages that the agent has not yet read stay queued for a later turn. If the session has `async_tools` enabled, it can stay `running` with no time limit. The client can send a new prompt before it goes idle, which can end open tool calls. It can also go idle with `requires_action` if a tool call still waits on the client.

          - `BetaManagedAgentsRetryStatusTerminal object`

            The session encountered a terminal error and will transition to `terminated` state.

      - `BetaManagedAgentsMCPAuthenticationFailedErrorObject object`

        Authentication to an MCP server failed.

        - `type: "mcp_authentication_failed_error"`

        - `mcp_server_name: string`

          Name of the MCP server that failed authentication.

        - `message: string`

          Human-readable error description.

        - `retry_status: BetaManagedAgentsRetryStatusRetrying or BetaManagedAgentsRetryStatusExhausted or BetaManagedAgentsRetryStatusTerminal`

          What the client should do next.

          - `BetaManagedAgentsRetryStatusRetrying object`

            The server is retrying automatically. Client should wait; the same error type may fire again as retrying, then once as exhausted when the retry budget runs out.

          - `BetaManagedAgentsRetryStatusExhausted object`

            This turn is dead and the session returns to idle. Client may send a new prompt. User messages that the agent has not yet read stay queued for a later turn. If the session has `async_tools` enabled, it can stay `running` with no time limit. The client can send a new prompt before it goes idle, which can end open tool calls. It can also go idle with `requires_action` if a tool call still waits on the client.

          - `BetaManagedAgentsRetryStatusTerminal object`

            The session encountered a terminal error and will transition to `terminated` state.

      - `BetaManagedAgentsBillingErrorObject object`

        The caller's organization or workspace cannot make model requests — out of credits or spend limit reached. Retrying with the same credentials will not succeed; the caller must resolve the billing state.

        - `type: "billing_error"`

        - `message: string`

          Human-readable error description.

        - `retry_status: BetaManagedAgentsRetryStatusRetrying or BetaManagedAgentsRetryStatusExhausted or BetaManagedAgentsRetryStatusTerminal`

          What the client should do next.

          - `BetaManagedAgentsRetryStatusRetrying object`

            The server is retrying automatically. Client should wait; the same error type may fire again as retrying, then once as exhausted when the retry budget runs out.

          - `BetaManagedAgentsRetryStatusExhausted object`

            This turn is dead and the session returns to idle. Client may send a new prompt. User messages that the agent has not yet read stay queued for a later turn. If the session has `async_tools` enabled, it can stay `running` with no time limit. The client can send a new prompt before it goes idle, which can end open tool calls. It can also go idle with `requires_action` if a tool call still waits on the client.

          - `BetaManagedAgentsRetryStatusTerminal object`

            The session encountered a terminal error and will transition to `terminated` state.

      - `BetaManagedAgentsCredentialHostUnreachableErrorObject object`

        An `environment_variable` credential's `auth.networking.allowed_hosts` includes a host the environment's network policy does not permit.

        - `type: "credential_host_unreachable_error"`

        - `credential_id: string`

          ID of the affected credential.

        - `message: string`

          Human-readable error description.

        - `retry_status: BetaManagedAgentsRetryStatusRetrying or BetaManagedAgentsRetryStatusExhausted or BetaManagedAgentsRetryStatusTerminal`

          What the client should do next.

          - `BetaManagedAgentsRetryStatusRetrying object`

            The server is retrying automatically. Client should wait; the same error type may fire again as retrying, then once as exhausted when the retry budget runs out.

          - `BetaManagedAgentsRetryStatusExhausted object`

            This turn is dead and the session returns to idle. Client may send a new prompt. User messages that the agent has not yet read stay queued for a later turn. If the session has `async_tools` enabled, it can stay `running` with no time limit. The client can send a new prompt before it goes idle, which can end open tool calls. It can also go idle with `requires_action` if a tool call still waits on the client.

          - `BetaManagedAgentsRetryStatusTerminal object`

            The session encountered a terminal error and will transition to `terminated` state.

        - `vault_id: string`

          ID of the vault containing the affected credential.

      - `BetaManagedAgentsToolUseLimitReachedErrorObject object`

        The turn stopped at one of two limits on tool use, not because a request failed. One limit is on tool-use rounds (one model response that calls tools, plus running those tools, is one round). The other is on model responses in a row that each request a single tool call and are cut off by the model's output or context limit before the call is complete. None of those calls runs. `message` states the limit that applied. The thread goes idle with `stop_reason: retries_exhausted` (a child thread then terminates); the next `user.message` starts a new turn. If the session has `async_tools` enabled, the thread can stay `running` first. It can also go idle with `requires_action`, without terminating, if a tool call still waits on the client.

        - `type: "tool_use_limit_reached_error"`

        - `message: string`

          Human-readable error description.

        - `retry_status: BetaManagedAgentsRetryStatusRetrying or BetaManagedAgentsRetryStatusExhausted or BetaManagedAgentsRetryStatusTerminal`

          What the client should do next.

          - `BetaManagedAgentsRetryStatusRetrying object`

            The server is retrying automatically. Client should wait; the same error type may fire again as retrying, then once as exhausted when the retry budget runs out.

          - `BetaManagedAgentsRetryStatusExhausted object`

            This turn is dead and the session returns to idle. Client may send a new prompt. User messages that the agent has not yet read stay queued for a later turn. If the session has `async_tools` enabled, it can stay `running` with no time limit. The client can send a new prompt before it goes idle, which can end open tool calls. It can also go idle with `requires_action` if a tool call still waits on the client.

          - `BetaManagedAgentsRetryStatusTerminal object`

            The session encountered a terminal error and will transition to `terminated` state.

      - `BetaManagedAgentsCompactionLimitReachedErrorObject object`

        The turn stopped because the context was compacted the maximum number of times in a row without the model producing a message or a tool call, not because a request failed. The thread goes idle with `stop_reason: retries_exhausted` (a child thread then terminates); the next `user.message` starts a new turn. If the session has `async_tools` enabled, the thread can stay `running` first. It can also go idle with `requires_action`, without terminating, if a tool call still waits on the client.

        - `type: "compaction_limit_reached_error"`

        - `message: string`

          Human-readable error description.

        - `retry_status: BetaManagedAgentsRetryStatusRetrying or BetaManagedAgentsRetryStatusExhausted or BetaManagedAgentsRetryStatusTerminal`

          What the client should do next.

          - `BetaManagedAgentsRetryStatusRetrying object`

            The server is retrying automatically. Client should wait; the same error type may fire again as retrying, then once as exhausted when the retry budget runs out.

          - `BetaManagedAgentsRetryStatusExhausted object`

            This turn is dead and the session returns to idle. Client may send a new prompt. User messages that the agent has not yet read stay queued for a later turn. If the session has `async_tools` enabled, it can stay `running` with no time limit. The client can send a new prompt before it goes idle, which can end open tool calls. It can also go idle with `requires_action` if a tool call still waits on the client.

          - `BetaManagedAgentsRetryStatusTerminal object`

            The session encountered a terminal error and will transition to `terminated` state.

      - `BetaManagedAgentsRepositoryAuthenticationErrorObject object`

        The repository host rejected the credentials, or required credentials and received none.

        - `type: "repository_authentication_error"`

        - `message: string`

          Human-readable error description.

        - `repository_url: string or null`

          URL of the repository that could not be cloned. Null when it could not be identified.

        - `retry_status: BetaManagedAgentsRetryStatusRetrying or BetaManagedAgentsRetryStatusExhausted or BetaManagedAgentsRetryStatusTerminal`

          What the client should do next. Always `retrying`: the session keeps running without the repository.

          - `BetaManagedAgentsRetryStatusRetrying object`

            The server is retrying automatically. Client should wait; the same error type may fire again as retrying, then once as exhausted when the retry budget runs out.

          - `BetaManagedAgentsRetryStatusExhausted object`

            This turn is dead and the session returns to idle. Client may send a new prompt. User messages that the agent has not yet read stay queued for a later turn. If the session has `async_tools` enabled, it can stay `running` with no time limit. The client can send a new prompt before it goes idle, which can end open tool calls. It can also go idle with `requires_action` if a tool call still waits on the client.

          - `BetaManagedAgentsRetryStatusTerminal object`

            The session encountered a terminal error and will transition to `terminated` state.

      - `BetaManagedAgentsRepositoryForbiddenErrorObject object`

        The repository host refused access to the repository.

        - `type: "repository_forbidden_error"`

        - `message: string`

          Human-readable error description.

        - `repository_url: string or null`

          URL of the repository that could not be cloned. Null when it could not be identified.

        - `retry_status: BetaManagedAgentsRetryStatusRetrying or BetaManagedAgentsRetryStatusExhausted or BetaManagedAgentsRetryStatusTerminal`

          What the client should do next. Always `retrying`: the session keeps running without the repository.

          - `BetaManagedAgentsRetryStatusRetrying object`

            The server is retrying automatically. Client should wait; the same error type may fire again as retrying, then once as exhausted when the retry budget runs out.

          - `BetaManagedAgentsRetryStatusExhausted object`

            This turn is dead and the session returns to idle. Client may send a new prompt. User messages that the agent has not yet read stay queued for a later turn. If the session has `async_tools` enabled, it can stay `running` with no time limit. The client can send a new prompt before it goes idle, which can end open tool calls. It can also go idle with `requires_action` if a tool call still waits on the client.

          - `BetaManagedAgentsRetryStatusTerminal object`

            The session encountered a terminal error and will transition to `terminated` state.

      - `BetaManagedAgentsRepositoryNotFoundErrorObject object`

        The repository host reported the repository as not found.

        - `type: "repository_not_found_error"`

        - `message: string`

          Human-readable error description.

        - `repository_url: string or null`

          URL of the repository that could not be cloned. Null when it could not be identified.

        - `retry_status: BetaManagedAgentsRetryStatusRetrying or BetaManagedAgentsRetryStatusExhausted or BetaManagedAgentsRetryStatusTerminal`

          What the client should do next. Always `retrying`: the session keeps running without the repository.

          - `BetaManagedAgentsRetryStatusRetrying object`

            The server is retrying automatically. Client should wait; the same error type may fire again as retrying, then once as exhausted when the retry budget runs out.

          - `BetaManagedAgentsRetryStatusExhausted object`

            This turn is dead and the session returns to idle. Client may send a new prompt. User messages that the agent has not yet read stay queued for a later turn. If the session has `async_tools` enabled, it can stay `running` with no time limit. The client can send a new prompt before it goes idle, which can end open tool calls. It can also go idle with `requires_action` if a tool call still waits on the client.

          - `BetaManagedAgentsRetryStatusTerminal object`

            The session encountered a terminal error and will transition to `terminated` state.

      - `BetaManagedAgentsRepositoryCheckoutErrorObject object`

        The requested branch or commit does not exist in the repository.

        - `type: "repository_checkout_error"`

        - `message: string`

          Human-readable error description.

        - `repository_url: string or null`

          URL of the repository that could not be cloned. Null when it could not be identified.

        - `retry_status: BetaManagedAgentsRetryStatusRetrying or BetaManagedAgentsRetryStatusExhausted or BetaManagedAgentsRetryStatusTerminal`

          What the client should do next. Always `retrying`: the session keeps running without the repository.

          - `BetaManagedAgentsRetryStatusRetrying object`

            The server is retrying automatically. Client should wait; the same error type may fire again as retrying, then once as exhausted when the retry budget runs out.

          - `BetaManagedAgentsRetryStatusExhausted object`

            This turn is dead and the session returns to idle. Client may send a new prompt. User messages that the agent has not yet read stay queued for a later turn. If the session has `async_tools` enabled, it can stay `running` with no time limit. The client can send a new prompt before it goes idle, which can end open tool calls. It can also go idle with `requires_action` if a tool call still waits on the client.

          - `BetaManagedAgentsRetryStatusTerminal object`

            The session encountered a terminal error and will transition to `terminated` state.

      - `BetaManagedAgentsRepositoryCloneErrorObject object`

        The repository could not be cloned.

        - `type: "repository_clone_error"`

        - `message: string`

          Human-readable error description.

        - `repository_url: string or null`

          URL of the repository that could not be cloned. Null when it could not be identified.

        - `retry_status: BetaManagedAgentsRetryStatusRetrying or BetaManagedAgentsRetryStatusExhausted or BetaManagedAgentsRetryStatusTerminal`

          What the client should do next. Always `retrying`: the session keeps running without the repository.

          - `BetaManagedAgentsRetryStatusRetrying object`

            The server is retrying automatically. Client should wait; the same error type may fire again as retrying, then once as exhausted when the retry budget runs out.

          - `BetaManagedAgentsRetryStatusExhausted object`

            This turn is dead and the session returns to idle. Client may send a new prompt. User messages that the agent has not yet read stay queued for a later turn. If the session has `async_tools` enabled, it can stay `running` with no time limit. The client can send a new prompt before it goes idle, which can end open tool calls. It can also go idle with `requires_action` if a tool call still waits on the client.

          - `BetaManagedAgentsRetryStatusTerminal object`

            The session encountered a terminal error and will transition to `terminated` state.

      - `BetaManagedAgentsMediaDownloadFailedErrorObject object`

        The agent went on without an image or document, because its URL could not be downloaded.

        - `type: "media_download_failed_error"`

        - `content_index: number or null`

          The block's zero-based position in that event's `content`. Null when the position is not known.

          format: int32

        - `event_id: string or null`

          The `id` of the event whose `content` holds the block. Null when the event is not known.

        - `message: string`

          Human-readable error description.

        - `retry_status: BetaManagedAgentsRetryStatusRetrying or BetaManagedAgentsRetryStatusExhausted or BetaManagedAgentsRetryStatusTerminal`

          What the client should do next. Always `retrying`: the session keeps running without the content block.

          - `BetaManagedAgentsRetryStatusRetrying object`

            The server is retrying automatically. Client should wait; the same error type may fire again as retrying, then once as exhausted when the retry budget runs out.

          - `BetaManagedAgentsRetryStatusExhausted object`

            This turn is dead and the session returns to idle. Client may send a new prompt. User messages that the agent has not yet read stay queued for a later turn. If the session has `async_tools` enabled, it can stay `running` with no time limit. The client can send a new prompt before it goes idle, which can end open tool calls. It can also go idle with `requires_action` if a tool call still waits on the client.

          - `BetaManagedAgentsRetryStatusTerminal object`

            The session encountered a terminal error and will transition to `terminated` state.

      - `BetaManagedAgentsMediaProcessingFailedErrorObject object`

        The agent went on without an image or document, because its content could not be read.

        - `type: "media_processing_failed_error"`

        - `content_index: number or null`

          The block's zero-based position in that event's `content`. Null when the position is not known.

          format: int32

        - `event_id: string or null`

          The `id` of the event whose `content` holds the block. Null when the event is not known.

        - `message: string`

          Human-readable error description.

        - `retry_status: BetaManagedAgentsRetryStatusRetrying or BetaManagedAgentsRetryStatusExhausted or BetaManagedAgentsRetryStatusTerminal`

          What the client should do next. Always `retrying`: the session keeps running without the content block.

          - `BetaManagedAgentsRetryStatusRetrying object`

            The server is retrying automatically. Client should wait; the same error type may fire again as retrying, then once as exhausted when the retry budget runs out.

          - `BetaManagedAgentsRetryStatusExhausted object`

            This turn is dead and the session returns to idle. Client may send a new prompt. User messages that the agent has not yet read stay queued for a later turn. If the session has `async_tools` enabled, it can stay `running` with no time limit. The client can send a new prompt before it goes idle, which can end open tool calls. It can also go idle with `requires_action` if a tool call still waits on the client.

          - `BetaManagedAgentsRetryStatusTerminal object`

            The session encountered a terminal error and will transition to `terminated` state.

      - `BetaManagedAgentsImageDimensionsTooLargeErrorObject object`

        The agent went on without an image, because its width or height is over the limit. The limit is lower on a model request with many images.

        - `type: "image_dimensions_too_large_error"`

        - `content_index: number or null`

          The block's zero-based position in that event's `content`. Null when the position is not known.

          format: int32

        - `event_id: string or null`

          The `id` of the event whose `content` holds the block. Null when the event is not known.

        - `message: string`

          Human-readable error description.

        - `retry_status: BetaManagedAgentsRetryStatusRetrying or BetaManagedAgentsRetryStatusExhausted or BetaManagedAgentsRetryStatusTerminal`

          What the client should do next. Always `retrying`: the session keeps running without the content block.

          - `BetaManagedAgentsRetryStatusRetrying object`

            The server is retrying automatically. Client should wait; the same error type may fire again as retrying, then once as exhausted when the retry budget runs out.

          - `BetaManagedAgentsRetryStatusExhausted object`

            This turn is dead and the session returns to idle. Client may send a new prompt. User messages that the agent has not yet read stay queued for a later turn. If the session has `async_tools` enabled, it can stay `running` with no time limit. The client can send a new prompt before it goes idle, which can end open tool calls. It can also go idle with `requires_action` if a tool call still waits on the client.

          - `BetaManagedAgentsRetryStatusTerminal object`

            The session encountered a terminal error and will transition to `terminated` state.

      - `BetaManagedAgentsFileNotFoundErrorObject object`

        The agent went on without an image or document, because its File no longer exists or the session cannot access it.

        - `type: "file_not_found_error"`

        - `content_index: number or null`

          The block's zero-based position in that event's `content`. Null when the position is not known.

          format: int32

        - `event_id: string or null`

          The `id` of the event whose `content` holds the block. Null when the event is not known.

        - `message: string`

          Human-readable error description.

        - `retry_status: BetaManagedAgentsRetryStatusRetrying or BetaManagedAgentsRetryStatusExhausted or BetaManagedAgentsRetryStatusTerminal`

          What the client should do next. Always `retrying`: the session keeps running without the content block.

          - `BetaManagedAgentsRetryStatusRetrying object`

            The server is retrying automatically. Client should wait; the same error type may fire again as retrying, then once as exhausted when the retry budget runs out.

          - `BetaManagedAgentsRetryStatusExhausted object`

            This turn is dead and the session returns to idle. Client may send a new prompt. User messages that the agent has not yet read stay queued for a later turn. If the session has `async_tools` enabled, it can stay `running` with no time limit. The client can send a new prompt before it goes idle, which can end open tool calls. It can also go idle with `requires_action` if a tool call still waits on the client.

          - `BetaManagedAgentsRetryStatusTerminal object`

            The session encountered a terminal error and will transition to `terminated` state.

      - `BetaManagedAgentsMediaRejectedErrorObject object`

        The agent went on without an image or document, because a model request was rejected for a cause that has no type of its own. The image or document may be fine.

        - `type: "media_rejected_error"`

        - `content_index: number or null`

          The block's zero-based position in that event's `content`. Null when the position is not known.

          format: int32

        - `event_id: string or null`

          The `id` of the event whose `content` holds the block. Null when the event is not known.

        - `message: string`

          Human-readable error description.

        - `retry_status: BetaManagedAgentsRetryStatusRetrying or BetaManagedAgentsRetryStatusExhausted or BetaManagedAgentsRetryStatusTerminal`

          What the client should do next. Always `retrying`: the session keeps running without the content block.

          - `BetaManagedAgentsRetryStatusRetrying object`

            The server is retrying automatically. Client should wait; the same error type may fire again as retrying, then once as exhausted when the retry budget runs out.

          - `BetaManagedAgentsRetryStatusExhausted object`

            This turn is dead and the session returns to idle. Client may send a new prompt. User messages that the agent has not yet read stay queued for a later turn. If the session has `async_tools` enabled, it can stay `running` with no time limit. The client can send a new prompt before it goes idle, which can end open tool calls. It can also go idle with `requires_action` if a tool call still waits on the client.

          - `BetaManagedAgentsRetryStatusTerminal object`

            The session encountered a terminal error and will transition to `terminated` state.

    - `processed_at: string`

      Timestamp when the error occurred.

      format: date-time

  - `BetaManagedAgentsSessionStatusRescheduledEvent object`

    Indicates the session is recovering from an error state and is rescheduled for execution.

    - `type: "session.status_rescheduled"`

    - `id: string`

      Unique identifier for this event.

    - `processed_at: string`

      Timestamp of status change.

      format: date-time

  - `BetaManagedAgentsSessionStatusRunningEvent object`

    Indicates the session is actively running and the agent is working.

    - `type: "session.status_running"`

    - `id: string`

      Unique identifier for this event.

    - `processed_at: string`

      Timestamp of status change.

      format: date-time

  - `BetaManagedAgentsSessionStatusIdleEvent object`

    Indicates the agent has paused and is awaiting user input.

    - `type: "session.status_idle"`

    - `id: string`

      Unique identifier for this event.

    - `processed_at: string`

      Timestamp of status change.

      format: date-time

    - `stop_details: BetaManagedAgentsSessionRefusalStopDetails or null`

      Structured information about why the session stopped. `null` when there is nothing more to report.

      - `type: "refusal"`

      - `category: "cyber" or "bio" or "frontier_llm" or 3 more or null`

        The policy category that triggered the refusal, or `null` when there is no named category. New values can be added over time.

        - `"cyber"`

        - `"bio"`

        - `"frontier_llm"`

        - `"reasoning_extraction"`

        - `"general_harms"`

        - `"cryptanalysis"`

      - `explanation: string or null`

        Human-readable explanation of the refusal, or `null` when none is available. The wording can change, so do not parse it.

    - `stop_reason: BetaManagedAgentsSessionEndTurn or BetaManagedAgentsSessionRequiresAction or BetaManagedAgentsSessionRetriesExhausted or 2 more`

      - `BetaManagedAgentsSessionEndTurn object`

        The agent completed its turn naturally and is ready for the next user message.

        - `type: "end_turn"`

      - `BetaManagedAgentsSessionRequiresAction object`

        The agent is idle waiting on one or more blocking user-input events (tool confirmation, custom tool result, etc.). Resolving all of them transitions the session back to running. If the session has `async_tools` enabled, it can also go back to running after some of them are resolved, after an accepted `user.message`, or with no input from the client.

        - `type: "requires_action"`

        - `event_ids: array of string`

          The ids of events the agent is blocked on. Resolving fewer than all re-emits `session.status_idle` with the remainder. If the session has `async_tools` enabled, it can go to `running` first, and the next idle event can list other ids. Several idle events can list the same id, so execute each call only once.

      - `BetaManagedAgentsSessionRetriesExhausted object`

        The turn ended because repeated errors exhausted the retry budget or an error escalated to `retry_status: 'exhausted'`.

        - `type: "retries_exhausted"`

      - `BetaManagedAgentsSessionBudgetReached object`

        The agent stopped because the session's tracked list cost reached its budget, or because its usage includes a model with no list price (which the budget cannot measure). Raise the budget to continue — or, if raising is rejected because a model has no list price, remove the budget.

        - `type: "budget_reached"`

      - `BetaManagedAgentsSessionRefusal object`

        The turn ended because the model's response was refused, for example by a safety classifier.

        - `type: "refusal"`

  - `BetaManagedAgentsSessionStatusTerminatedEvent object`

    Indicates the session has terminated, either due to an error or completion.

    - `type: "session.status_terminated"`

    - `id: string`

      Unique identifier for this event.

    - `processed_at: string`

      Timestamp of status change.

      format: date-time

  - `BetaManagedAgentsSessionThreadCreatedEvent object`

    Emitted when a child thread is created. Written to the parent thread's output stream so clients observing the session see child creation.

    - `type: "session.thread_created"`

    - `id: string`

      Unique identifier for this event.

    - `agent_name: string`

      Name of the callable agent the thread runs.

    - `processed_at: string`

      Timestamp when the thread was created.

      format: date-time

    - `session_thread_id: string`

      Public `sthr_` ID of the newly created thread.

    - `workflow_run_id: string or null`

      Identifier of the workflow run that created the thread, or `null` for any other thread.

  - `BetaManagedAgentsSpanOutcomeEvaluationStartEvent object`

    Emitted when an outcome evaluation cycle begins.

    - `type: "span.outcome_evaluation_start"`

    - `id: string`

      Unique identifier for this event.

    - `iteration: number`

      0-indexed revision cycle. 0 is the first evaluation; 1 is the re-evaluation after the first revision; etc.

      format: int32

    - `outcome_id: string`

      The `outc_` ID of the outcome being evaluated.

    - `processed_at: string`

      Timestamp when outcome evaluation started.

      format: date-time

  - `BetaManagedAgentsSpanOutcomeEvaluationEndEvent object`

    Emitted when an outcome evaluation cycle completes. Carries the verdict and aggregate token usage. A verdict of `needs_revision` means another evaluation cycle follows; `satisfied`, `max_iterations_reached`, `failed`, or `interrupted` are terminal — no further evaluation cycles follow.

    - `type: "span.outcome_evaluation_end"`

    - `id: string`

      Unique identifier for this event.

    - `explanation: string`

      Human-readable explanation of the verdict. For `needs_revision`, describes which criteria failed and why.

    - `iteration: number`

      0-indexed revision cycle, matching the corresponding `span.outcome_evaluation_start`.

      format: int32

    - `outcome_evaluation_start_id: string`

      The id of the corresponding `span.outcome_evaluation_start` event.

    - `outcome_id: string`

      The `outc_` ID of the outcome being evaluated.

    - `processed_at: string`

      Timestamp when outcome evaluation ended.

      format: date-time

    - `result: string`

      Evaluation verdict. 'satisfied': criteria met, session goes idle. 'needs_revision': criteria not met, another revision cycle follows. 'max_iterations_reached': evaluation budget exhausted with criteria still unmet — one final acknowledgment turn follows before the session goes idle, but no further evaluation runs. 'failed': grader determined the rubric does not apply to the deliverables. 'interrupted': user sent an interrupt while evaluation was in progress.

    - `usage: BetaManagedAgentsSpanModelUsage`

      Aggregate token usage for this evaluation cycle. Sums across all grader model requests within the cycle.

      - `cache_creation_input_tokens: number`

        Tokens used to create prompt cache in this request.

        format: int32

      - `cache_read_input_tokens: number`

        Tokens read from prompt cache in this request.

        format: int32

      - `input_tokens: number`

        Input tokens consumed by this request.

        format: int32

      - `output_tokens: number`

        Output tokens generated by this request.

        format: int32

      - `speed: optional "standard" or "fast" or null`

        Inference speed tier this request actually ran at. Mirrors `usage.speed` on /v1/messages. Only present when the fast-mode beta is active.

        - `"standard"`

        - `"fast"`

  - `BetaManagedAgentsSpanModelRequestStartEvent object`

    Emitted when a model request is initiated by the agent.

    - `type: "span.model_request_start"`

    - `id: string`

      Unique identifier for this event.

    - `processed_at: string`

      Timestamp when the model request started.

      format: date-time

  - `BetaManagedAgentsSpanModelRequestEndEvent object`

    Emitted when a model request completes.

    - `type: "span.model_request_end"`

    - `id: string`

      Unique identifier for this event.

    - `is_error: boolean or null`

      Whether the model request resulted in an error.

    - `model_request_start_id: string`

      The id of the corresponding `span.model_request_start` event.

    - `model_usage: BetaManagedAgentsSpanModelUsage`

      Token usage for this model request.

    - `processed_at: string`

      Timestamp when the model request completed.

      format: date-time

  - `BetaManagedAgentsSpanOutcomeEvaluationOngoingEvent object`

    Periodic heartbeat emitted while an outcome evaluation cycle is in progress. Distinguishes 'evaluation is actively running' from 'evaluation is stuck' between the corresponding `span.outcome_evaluation_start` and `span.outcome_evaluation_end` events.

    - `type: "span.outcome_evaluation_ongoing"`

    - `id: string`

      Unique identifier for this event.

    - `iteration: number`

      0-indexed revision cycle, matching the corresponding `span.outcome_evaluation_start`.

      format: int32

    - `outcome_id: string`

      The `outc_` ID of the outcome being evaluated.

    - `processed_at: string`

      Timestamp when this heartbeat was emitted.

      format: date-time

  - `BetaManagedAgentsUserDefineOutcomeEvent object`

    Echo of a `user.define_outcome` input event. Carries the server-generated `outcome_id` that subsequent `span.outcome_evaluation_*` events reference.

    - `type: "user.define_outcome"`

    - `id: string`

      Unique identifier for this event.

    - `description: string`

      What the agent should produce. Copied from the input event.

    - `max_iterations: number or null`

      Evaluate-then-revise cycles before giving up. Default 3, max 20.

      format: int32

    - `outcome_id: string`

      Server-generated `outc_` ID for this outcome. Referenced by `span.outcome_evaluation_*` events and the session's `outcome_evaluations` list.

    - `processed_at: string`

      Timestamp when the outcome was accepted.

      format: date-time

    - `rubric: BetaManagedAgentsFileRubric or BetaManagedAgentsTextRubric`

      How to grade the outcome. File rubrics are currently resolved to their text content; clients should handle both variants.

      - `BetaManagedAgentsFileRubric object`

        Rubric referenced by a file uploaded via the Files API.

        - `type: "file"`

        - `file_id: string`

          ID of the rubric file.

      - `BetaManagedAgentsTextRubric object`

        Rubric content provided inline as text.

        - `type: "text"`

        - `content: string`

          Rubric content. Plain text or markdown — the grader treats it as freeform text.

  - `BetaManagedAgentsSessionDeletedEvent object`

    Emitted when a session has been deleted. Terminates any active event stream — no further events will be emitted for this session.

    - `type: "session.deleted"`

    - `id: string`

      Unique identifier for this event.

    - `processed_at: string`

      Timestamp when the session was deleted.

      format: date-time

  - `BetaManagedAgentsSessionThreadStatusRunningEvent object`

    A session thread has begun executing. Emitted on the thread's own stream and cross-posted to the primary stream for child threads.

    - `type: "session.thread_status_running"`

    - `id: string`

      Unique identifier for this event.

    - `agent_name: string`

      Name of the agent the thread runs.

    - `processed_at: string`

      Timestamp of the status transition.

      format: date-time

    - `session_thread_id: string`

      Public sthr_ ID of the thread that started running.

  - `BetaManagedAgentsSessionThreadStatusIdleEvent object`

    A session thread has yielded and is awaiting input. Emitted on the thread's own stream and cross-posted to the primary stream for child threads.

    - `type: "session.thread_status_idle"`

    - `id: string`

      Unique identifier for this event.

    - `agent_name: string`

      Name of the agent the thread runs.

    - `processed_at: string`

      Timestamp of the status transition.

      format: date-time

    - `session_thread_id: string`

      Public sthr_ ID of the thread that went idle.

    - `stop_details: BetaManagedAgentsSessionRefusalStopDetails or null`

      Structured information about why the thread stopped. `null` when there is nothing more to report.

    - `stop_reason: BetaManagedAgentsSessionEndTurn or BetaManagedAgentsSessionRequiresAction or BetaManagedAgentsSessionRetriesExhausted or 2 more`

      - `BetaManagedAgentsSessionEndTurn object`

        The agent completed its turn naturally and is ready for the next user message.

      - `BetaManagedAgentsSessionRequiresAction object`

        The agent is idle waiting on one or more blocking user-input events (tool confirmation, custom tool result, etc.). Resolving all of them transitions the session back to running. If the session has `async_tools` enabled, it can also go back to running after some of them are resolved, after an accepted `user.message`, or with no input from the client.

      - `BetaManagedAgentsSessionRetriesExhausted object`

        The turn ended because repeated errors exhausted the retry budget or an error escalated to `retry_status: 'exhausted'`.

      - `BetaManagedAgentsSessionBudgetReached object`

        The agent stopped because the session's tracked list cost reached its budget, or because its usage includes a model with no list price (which the budget cannot measure). Raise the budget to continue — or, if raising is rejected because a model has no list price, remove the budget.

      - `BetaManagedAgentsSessionRefusal object`

        The turn ended because the model's response was refused, for example by a safety classifier.

  - `BetaManagedAgentsSessionThreadStatusTerminatedEvent object`

    A session thread has terminated and will accept no further input. Emitted on the thread's own stream and cross-posted to the primary stream for child threads.

    - `type: "session.thread_status_terminated"`

    - `id: string`

      Unique identifier for this event.

    - `agent_name: string`

      Name of the agent the thread runs.

    - `processed_at: string`

      Timestamp of the status transition.

      format: date-time

    - `session_thread_id: string`

      Public sthr_ ID of the thread that terminated.

  - `BetaManagedAgentsUserToolResultEvent object`

    Event sent by the client providing the result of an agent-toolset tool execution. Only valid on `self_hosted` environments, where sandbox-routed tools are executed by the client rather than the server.

    - `type: "user.tool_result"`

    - `id: string`

      Unique identifier for this event.

    - `tool_use_id: string`

      The id of the `agent.tool_use` event this result corresponds to, which can be found in the last `session.status_idle` [event's](https://platform.claude.com/docs/en/api/beta/sessions/events/list?sdk=http#beta_managed_agents_session_requires_action.event_ids) `stop_reason.event_ids` field. If the session has `async_tools` enabled, the session may never enter the idle state, so watch for `agent.tool_use` events and not session status. Run a call only if its `evaluated_permission` is `allow`, or after a `user.tool_confirmation` allows it.

    - `content: optional array of BetaManagedAgentsTextBlock or BetaManagedAgentsImageBlock or BetaManagedAgentsDocumentBlock or BetaManagedAgentsSearchResultBlock`

      The result content returned by the tool.

      - `BetaManagedAgentsTextBlock object`

        Regular text content.

      - `BetaManagedAgentsImageBlock object`

        Image content specified directly as base64 data or as a reference via a URL.

      - `BetaManagedAgentsDocumentBlock object`

        Document content, either specified directly as base64 data, as text, or as a reference via a URL.

      - `BetaManagedAgentsSearchResultBlock object`

        A block containing a web search result.

    - `is_error: optional boolean or null`

      Whether the tool execution resulted in an error.

    - `processed_at: optional string or null`

      Timestamp when this result was processed.

      format: date-time

    - `session_thread_id: optional string or null`

      Set by the server to the subagent thread this result was routed to. Omitted when it was routed to the primary thread.

  - `BetaManagedAgentsSessionThreadStatusRescheduledEvent object`

    A session thread hit a transient error and is retrying automatically. Emitted on the thread's own stream and cross-posted to the primary stream for child threads.

    - `type: "session.thread_status_rescheduled"`

    - `id: string`

      Unique identifier for this event.

    - `agent_name: string`

      Name of the agent the thread runs.

    - `processed_at: string`

      Timestamp of the status transition.

      format: date-time

    - `session_thread_id: string`

      Public sthr_ ID of the thread that is retrying.

  - `BetaManagedAgentsSessionUpdatedEvent object`

    Emitted when an UpdateSession request changed at least one field. Carries only the fields that changed; absent fields were not part of the update. The new configuration applies from the next turn.

    - `type: "session.updated"`

    - `id: string`

      Unique identifier for this event.

    - `processed_at: string`

      Timestamp when the update was applied.

      format: date-time

    - `agent: optional BetaManagedAgentsSessionAgent or null`

      The session's effective agent configuration after the update. Present only when the update changed `agent` (tools or mcp_servers); when present it is the full materialised snapshot, not a diff.

      - `type: "agent"`

      - `id: string`

      - `description: string or null`

      - `execution_identity: BetaManagedAgentsExecutionIdentity`

        Execution principal snapshotted from the agent at session creation. Always present; `{"type": "service_account"}` when runs carry no customer-named principal.

        - `BetaManagedAgentsAWSRoleExecutionIdentity object`

          An AWS IAM role principal as returned in API responses.

          - `type: "aws_role"`

          - `role_arn: string`

            The IAM role's ARN.

        - `BetaManagedAgentsServiceAccountExecutionIdentity object`

          The Anthropic-managed service account as returned in API responses.

          - `type: "service_account"`

      - `mcp_servers: array of BetaManagedAgentsMCPServerURLDefinition`

        - `type: "url"`

        - `name: string`

        - `url: string`

      - `model: BetaManagedAgentsModelConfig`

        Model identifier and configuration.

        - `id: BetaManagedAgentsModel`

          The model that will power your agent.

          See [models](https://docs.anthropic.com/en/docs/models-overview) for additional details and options.

          - `"claude-opus-5-6"`

            Powerful intelligence for coding, knowledge work, and long-running agents

          - `"claude-sonnet-5-6"`

            Efficient model for coding and agents

          - `"claude-fable-5-2"`

            Built for the most ambitious work in coding, enterprise workflows, and the sciences

          - `"claude-haiku-5-5"`

            Fastest model for high-volume, real-time tasks

          - `"claude-sonnet-5-5"`

            Efficient model for coding and agents

          - `"claude-opus-5-5"`

            Powerful intelligence for coding, knowledge work, and long-running agents

          - `"claude-fable-5-1"`

            Frontier intelligence for ambitious tasks across coding, scientific discovery, and enterprise workflows

          - `"claude-sonnet-5"`

            Efficient model for coding and agents

          - `"claude-fable-5"`

            Next generation of intelligence for the hardest knowledge work and coding problems

          - `"claude-opus-5"`

            Powerful intelligence for long-running agents and coding

          - `"claude-opus-4-8"`

            Powerful intelligence for long-running agents and coding

          - `"claude-opus-4-7"`

            Powerful intelligence for long-running agents and coding

          - `"claude-opus-4-6"`

            Powerful intelligence for long-running agents and coding

          - `"claude-sonnet-4-6"`

            Best combination of speed and intelligence

          - `"claude-haiku-4-5"`

          - `"claude-haiku-4-5-20251001"`

          - `"claude-opus-4-5"`

            **Deprecated**: Will reach end-of-life on January 22, 2027. Please migrate to claude-opus-5-5. Visit https://docs.anthropic.com/en/docs/resources/model-deprecations for more information.

            Powerful intelligence for long-running agents and coding

          - `"claude-opus-4-5-20251101"`

            **Deprecated**: Will reach end-of-life on January 22, 2027. Please migrate to claude-opus-5-5. Visit https://docs.anthropic.com/en/docs/resources/model-deprecations for more information.

            Powerful intelligence for long-running agents and coding

          - `string`

        - `effort: optional BetaManagedAgentsEffortLow or BetaManagedAgentsEffortMedium or BetaManagedAgentsEffortHigh or 2 more`

          How hard Claude works on each inference call. One of `low`, `medium`, `high`, `xhigh`, `max`. Always present; resolved to the per-model default at save time when not supplied.

          - `BetaManagedAgentsEffortLow object`

            Low effort. Favors latency over reasoning depth.

            - `type: "low"`

          - `BetaManagedAgentsEffortMedium object`

            Medium effort. Balances latency and reasoning depth.

            - `type: "medium"`

          - `BetaManagedAgentsEffortHigh object`

            High effort. Favors reasoning depth.

            - `type: "high"`

          - `BetaManagedAgentsEffortXHigh object`

            Extra-high effort. Not all models accept this level.

            - `type: "xhigh"`

          - `BetaManagedAgentsEffortMax object`

            Maximum effort. Favors reasoning depth over latency.

            - `type: "max"`

        - `inference_geo: optional string`

          Geographic region for model inference. When unset, requests fall through to the workspace's default_inference_geo.

        - `speed: optional "standard" or "fast"`

          Inference speed mode. `fast` provides significantly faster output token generation at premium pricing. Defaults to `standard`. Not all models support `fast`; invalid combinations are rejected at create time.

          - `"standard"`

          - `"fast"`

      - `multiagent: BetaManagedAgentsSessionMultiagent or null`

        Resolved multiagent orchestration configuration. Null when the agent is single-threaded.

        - `BetaManagedAgentsSessionMultiagentCoordinator object`

          Resolved coordinator topology with full agent definitions for each roster member.

          - `type: "coordinator"`

          - `agents: array of BetaManagedAgentsSessionThreadAgent or BetaManagedAgentsAdvisor`

            Full `agent` definitions the coordinator may spawn as session threads.

            - `BetaManagedAgentsSessionThreadAgent object`

              Resolved `agent` definition for a single `session_thread`. Snapshot of the agent at thread creation time. The multiagent roster is not repeated here; read it from `Session.agent`.

              - `type: "agent"`

              - `id: string`

              - `description: string or null`

              - `execution_identity: BetaManagedAgentsExecutionIdentity`

                Execution principal snapshotted from the agent at session creation. Always present; `{"type": "service_account"}` when runs carry no customer-named principal.

              - `mcp_servers: array of BetaManagedAgentsMCPServerURLDefinition`

                - `type: "url"`

                - `name: string`

                - `url: string`

              - `model: BetaManagedAgentsModelConfig`

                Model identifier and configuration.

              - `name: string`

              - `skills: array of BetaManagedAgentsAnthropicSkill or BetaManagedAgentsCustomSkill`

                - `BetaManagedAgentsAnthropicSkill object`

                  A resolved Anthropic-managed skill.

                  - `type: "anthropic"`

                  - `skill_id: string`

                  - `version: string`

                - `BetaManagedAgentsCustomSkill object`

                  A resolved user-created custom skill.

                  - `type: "custom"`

                  - `skill_id: string`

                  - `version: string`

              - `system: string or null`

              - `tools: array of BetaManagedAgentsAgentToolset20260401 or BetaManagedAgentsMCPToolset or BetaManagedAgentsCustomTool`

                - `BetaManagedAgentsAgentToolset20260401 object`

                  - `type: "agent_toolset_20260401"`

                  - `configs: array of BetaManagedAgentsAgentToolConfig`

                    - `BetaManagedAgentsBashToolConfig object`

                      Configuration for the bash tool.

                      - `type: "bash"`

                      - `enabled: boolean`

                      - `name: "bash"`

                      - `permission_policy: BetaManagedAgentsAlwaysAllowPolicy or BetaManagedAgentsAlwaysAskPolicy or BetaManagedAgentsAutoPolicy`

                        Permission policy for tool execution.

                        - `BetaManagedAgentsAlwaysAllowPolicy object`

                          Tool calls are automatically approved without user confirmation.

                          - `type: "always_allow"`

                        - `BetaManagedAgentsAlwaysAskPolicy object`

                          Tool calls require user confirmation before execution.

                          - `type: "always_ask"`

                        - `BetaManagedAgentsAutoPolicy object`

                          The server decides each tool call individually: it judges, from the tool, its input, and the session content so far, whether the call is safe to execute or high-risk, and evaluates it to allow when judged safe and to deny when judged high-risk. A call the server cannot reach a judgement on evaluates to ask, or for some causes to deny, for example when the organization is out of credits or has reached a spend limit.

                          - `type: "auto"`

                    - `BetaManagedAgentsEditToolConfig object`

                      Configuration for the edit tool.

                      - `type: "edit"`

                      - `enabled: boolean`

                      - `name: "edit"`

                      - `permission_policy: BetaManagedAgentsAlwaysAllowPolicy or BetaManagedAgentsAlwaysAskPolicy or BetaManagedAgentsAutoPolicy`

                        Permission policy for tool execution.

                        - `BetaManagedAgentsAlwaysAllowPolicy object`

                          Tool calls are automatically approved without user confirmation.

                        - `BetaManagedAgentsAlwaysAskPolicy object`

                          Tool calls require user confirmation before execution.

                        - `BetaManagedAgentsAutoPolicy object`

                          The server decides each tool call individually: it judges, from the tool, its input, and the session content so far, whether the call is safe to execute or high-risk, and evaluates it to allow when judged safe and to deny when judged high-risk. A call the server cannot reach a judgement on evaluates to ask, or for some causes to deny, for example when the organization is out of credits or has reached a spend limit.

                    - `BetaManagedAgentsReadToolConfig object`

                      Configuration for the read tool.

                      - `type: "read"`

                      - `enabled: boolean`

                      - `name: "read"`

                      - `permission_policy: BetaManagedAgentsAlwaysAllowPolicy or BetaManagedAgentsAlwaysAskPolicy or BetaManagedAgentsAutoPolicy`

                        Permission policy for tool execution.

                        - `BetaManagedAgentsAlwaysAllowPolicy object`

                          Tool calls are automatically approved without user confirmation.

                        - `BetaManagedAgentsAlwaysAskPolicy object`

                          Tool calls require user confirmation before execution.

                        - `BetaManagedAgentsAutoPolicy object`

                          The server decides each tool call individually: it judges, from the tool, its input, and the session content so far, whether the call is safe to execute or high-risk, and evaluates it to allow when judged safe and to deny when judged high-risk. A call the server cannot reach a judgement on evaluates to ask, or for some causes to deny, for example when the organization is out of credits or has reached a spend limit.

                    - `BetaManagedAgentsWriteToolConfig object`

                      Configuration for the write tool.

                      - `type: "write"`

                      - `enabled: boolean`

                      - `name: "write"`

                      - `permission_policy: BetaManagedAgentsAlwaysAllowPolicy or BetaManagedAgentsAlwaysAskPolicy or BetaManagedAgentsAutoPolicy`

                        Permission policy for tool execution.

                        - `BetaManagedAgentsAlwaysAllowPolicy object`

                          Tool calls are automatically approved without user confirmation.

                        - `BetaManagedAgentsAlwaysAskPolicy object`

                          Tool calls require user confirmation before execution.

                        - `BetaManagedAgentsAutoPolicy object`

                          The server decides each tool call individually: it judges, from the tool, its input, and the session content so far, whether the call is safe to execute or high-risk, and evaluates it to allow when judged safe and to deny when judged high-risk. A call the server cannot reach a judgement on evaluates to ask, or for some causes to deny, for example when the organization is out of credits or has reached a spend limit.

                    - `BetaManagedAgentsGlobToolConfig object`

                      Configuration for the glob tool.

                      - `type: "glob"`

                      - `enabled: boolean`

                      - `name: "glob"`

                      - `permission_policy: BetaManagedAgentsAlwaysAllowPolicy or BetaManagedAgentsAlwaysAskPolicy or BetaManagedAgentsAutoPolicy`

                        Permission policy for tool execution.

                        - `BetaManagedAgentsAlwaysAllowPolicy object`

                          Tool calls are automatically approved without user confirmation.

                        - `BetaManagedAgentsAlwaysAskPolicy object`

                          Tool calls require user confirmation before execution.

                        - `BetaManagedAgentsAutoPolicy object`

                          The server decides each tool call individually: it judges, from the tool, its input, and the session content so far, whether the call is safe to execute or high-risk, and evaluates it to allow when judged safe and to deny when judged high-risk. A call the server cannot reach a judgement on evaluates to ask, or for some causes to deny, for example when the organization is out of credits or has reached a spend limit.

                    - `BetaManagedAgentsGrepToolConfig object`

                      Configuration for the grep tool.

                      - `type: "grep"`

                      - `enabled: boolean`

                      - `name: "grep"`

                      - `permission_policy: BetaManagedAgentsAlwaysAllowPolicy or BetaManagedAgentsAlwaysAskPolicy or BetaManagedAgentsAutoPolicy`

                        Permission policy for tool execution.

                        - `BetaManagedAgentsAlwaysAllowPolicy object`

                          Tool calls are automatically approved without user confirmation.

                        - `BetaManagedAgentsAlwaysAskPolicy object`

                          Tool calls require user confirmation before execution.

                        - `BetaManagedAgentsAutoPolicy object`

                          The server decides each tool call individually: it judges, from the tool, its input, and the session content so far, whether the call is safe to execute or high-risk, and evaluates it to allow when judged safe and to deny when judged high-risk. A call the server cannot reach a judgement on evaluates to ask, or for some causes to deny, for example when the organization is out of credits or has reached a spend limit.

                    - `BetaManagedAgentsWebFetchToolConfig object`

                      Configuration for the web_fetch tool.

                      - `type: "web_fetch"`

                      - `enabled: boolean`

                      - `name: "web_fetch"`

                      - `permission_policy: BetaManagedAgentsAlwaysAllowPolicy or BetaManagedAgentsAlwaysAskPolicy or BetaManagedAgentsAutoPolicy`

                        Permission policy for tool execution.

                        - `BetaManagedAgentsAlwaysAllowPolicy object`

                          Tool calls are automatically approved without user confirmation.

                        - `BetaManagedAgentsAlwaysAskPolicy object`

                          Tool calls require user confirmation before execution.

                        - `BetaManagedAgentsAutoPolicy object`

                          The server decides each tool call individually: it judges, from the tool, its input, and the session content so far, whether the call is safe to execute or high-risk, and evaluates it to allow when judged safe and to deny when judged high-risk. A call the server cannot reach a judgement on evaluates to ask, or for some causes to deny, for example when the organization is out of credits or has reached a spend limit.

                      - `url_sources: BetaManagedAgentsWebFetchURLSources or null`

                        Which sources contribute URLs the tool may fetch, always in the object form. Null when not set, which allows every source.

                        - `client_tool_results: BetaManagedAgentsWebFetchURLSourceToolFilter or null`

                          Which custom tools' results contribute URLs that may be fetched. Null when not set, which allows every custom tool's results.

                          - `BetaManagedAgentsWebFetchURLSourceAll object`

                            Every URL from this source may be fetched. This is the default.

                            - `type: "all"`

                          - `BetaManagedAgentsWebFetchURLSourceNone object`

                            This source contributes no URLs that may be fetched.

                            - `type: "none"`

                          - `BetaManagedAgentsWebFetchURLSourceOnly object`

                            Only the named tools' results contribute URLs that may be fetched.

                            - `type: "only"`

                            - `tools: array of BetaManagedAgentsWebFetchURLSourceToolReference`

                              The tools whose results contribute. Between 1 and 128 entries, each with a different name. An empty list is rejected; use "none" to allow no tool's results.

                              - `type: "tool_reference"`

                                Must be "tool_reference".

                              - `name: string`

                                Name of the tool. Compared exactly, so upper and lower case letters are different.

                                minLength: 1, maxLength: 128

                          - `BetaManagedAgentsWebFetchURLSourceExcept object`

                            Every tool's results contribute URLs that may be fetched, except the named tools' results.

                            - `type: "except"`

                            - `tools: array of BetaManagedAgentsWebFetchURLSourceToolReference`

                              The tools whose results do not contribute. Between 1 and 128 entries, each with a different name. An empty list is rejected; use "all" to leave out no tool's results.

                              - `type: "tool_reference"`

                                Must be "tool_reference".

                              - `name: string`

                                Name of the tool. Compared exactly, so upper and lower case letters are different.

                                minLength: 1, maxLength: 128

                        - `server_tool_results: BetaManagedAgentsWebFetchURLSourceToolFilter or null`

                          Which of the web_search and web_fetch tools' results contribute URLs that may be fetched. Null when not set, which allows both.

                        - `user_input: BetaManagedAgentsWebFetchURLSourceUserInput or null`

                          Whether URLs in the text of user messages may be fetched. Null when not set, which allows them.

                          - `BetaManagedAgentsWebFetchURLSourceAll object`

                            Every URL from this source may be fetched. This is the default.

                          - `BetaManagedAgentsWebFetchURLSourceNone object`

                            This source contributes no URLs that may be fetched.

                      - `allowed_domains: optional array of string`

                      - `blocked_domains: optional array of string`

                      - `max_content_tokens: optional number or null`

                        format: int32

                    - `BetaManagedAgentsWebSearchToolConfig object`

                      Configuration for the web_search tool.

                      - `type: "web_search"`

                      - `enabled: boolean`

                      - `name: "web_search"`

                      - `permission_policy: BetaManagedAgentsAlwaysAllowPolicy or BetaManagedAgentsAlwaysAskPolicy or BetaManagedAgentsAutoPolicy`

                        Permission policy for tool execution.

                        - `BetaManagedAgentsAlwaysAllowPolicy object`

                          Tool calls are automatically approved without user confirmation.

                        - `BetaManagedAgentsAlwaysAskPolicy object`

                          Tool calls require user confirmation before execution.

                        - `BetaManagedAgentsAutoPolicy object`

                          The server decides each tool call individually: it judges, from the tool, its input, and the session content so far, whether the call is safe to execute or high-risk, and evaluates it to allow when judged safe and to deny when judged high-risk. A call the server cannot reach a judgement on evaluates to ask, or for some causes to deny, for example when the organization is out of credits or has reached a spend limit.

                      - `allowed_domains: optional array of string`

                      - `blocked_domains: optional array of string`

                      - `user_location: optional BetaManagedAgentsUserLocation or null`

                        Approximate user location for search result localization.

                        - `type: "approximate"`

                          Location precision. Only "approximate" is supported.

                        - `city: optional string or null`

                          City name.

                          minLength: 1, maxLength: 255

                        - `country: optional string or null`

                          Two-letter ISO 3166-1 country code, uppercase.

                          pattern: ^[A-Z]{2}$

                        - `region: optional string or null`

                          Region or state name.

                          minLength: 1, maxLength: 255

                        - `timezone: optional string or null`

                          IANA timezone identifier, e.g. "America/Los_Angeles".

                          minLength: 1, maxLength: 255

                  - `default_config: BetaManagedAgentsAgentToolsetDefaultConfig`

                    Resolved default configuration for agent tools.

                    - `enabled: boolean`

                    - `permission_policy: BetaManagedAgentsAlwaysAllowPolicy or BetaManagedAgentsAlwaysAskPolicy or BetaManagedAgentsAutoPolicy`

                      Permission policy for tool execution.

                      - `BetaManagedAgentsAlwaysAllowPolicy object`

                        Tool calls are automatically approved without user confirmation.

                      - `BetaManagedAgentsAlwaysAskPolicy object`

                        Tool calls require user confirmation before execution.

                      - `BetaManagedAgentsAutoPolicy object`

                        The server decides each tool call individually: it judges, from the tool, its input, and the session content so far, whether the call is safe to execute or high-risk, and evaluates it to allow when judged safe and to deny when judged high-risk. A call the server cannot reach a judgement on evaluates to ask, or for some causes to deny, for example when the organization is out of credits or has reached a spend limit.

                - `BetaManagedAgentsMCPToolset object`

                  - `type: "mcp_toolset"`

                  - `configs: array of BetaManagedAgentsMCPToolConfig`

                    - `enabled: boolean`

                    - `name: string`

                    - `permission_policy: BetaManagedAgentsAlwaysAllowPolicy or BetaManagedAgentsAlwaysAskPolicy or BetaManagedAgentsAutoPolicy`

                      Permission policy for tool execution.

                      - `BetaManagedAgentsAlwaysAllowPolicy object`

                        Tool calls are automatically approved without user confirmation.

                      - `BetaManagedAgentsAlwaysAskPolicy object`

                        Tool calls require user confirmation before execution.

                      - `BetaManagedAgentsAutoPolicy object`

                        The server decides each tool call individually: it judges, from the tool, its input, and the session content so far, whether the call is safe to execute or high-risk, and evaluates it to allow when judged safe and to deny when judged high-risk. A call the server cannot reach a judgement on evaluates to ask, or for some causes to deny, for example when the organization is out of credits or has reached a spend limit.

                  - `default_config: BetaManagedAgentsMCPToolsetDefaultConfig`

                    Resolved default configuration for all tools from an MCP server.

                    - `enabled: boolean`

                    - `permission_policy: BetaManagedAgentsAlwaysAllowPolicy or BetaManagedAgentsAlwaysAskPolicy or BetaManagedAgentsAutoPolicy`

                      Permission policy for tool execution.

                      - `BetaManagedAgentsAlwaysAllowPolicy object`

                        Tool calls are automatically approved without user confirmation.

                      - `BetaManagedAgentsAlwaysAskPolicy object`

                        Tool calls require user confirmation before execution.

                      - `BetaManagedAgentsAutoPolicy object`

                        The server decides each tool call individually: it judges, from the tool, its input, and the session content so far, whether the call is safe to execute or high-risk, and evaluates it to allow when judged safe and to deny when judged high-risk. A call the server cannot reach a judgement on evaluates to ask, or for some causes to deny, for example when the organization is out of credits or has reached a spend limit.

                  - `mcp_server_name: string`

                - `BetaManagedAgentsCustomTool object`

                  A custom tool as returned in API responses.

                  - `type: "custom"`

                  - `description: string`

                  - `input_schema: BetaManagedAgentsCustomToolInputSchema`

                    JSON Schema for custom tool input parameters.

                    - `type: "object"`

                    - `properties: optional map[unknown] or null`

                    - `required: optional array of string or null`

                  - `name: string`

                  - `permission_policy: optional BetaManagedAgentsAlwaysAllowPolicy or BetaManagedAgentsAlwaysAskPolicy or BetaManagedAgentsAutoPolicy`

                    Permission policy for this tool. Can be absent when none was set, which means always_allow.

                    - `BetaManagedAgentsAlwaysAllowPolicy object`

                      Tool calls are automatically approved without user confirmation.

                    - `BetaManagedAgentsAlwaysAskPolicy object`

                      Tool calls require user confirmation before execution.

                    - `BetaManagedAgentsAutoPolicy object`

                      The server decides each tool call individually: it judges, from the tool, its input, and the session content so far, whether the call is safe to execute or high-risk, and evaluates it to allow when judged safe and to deny when judged high-risk. A call the server cannot reach a judgement on evaluates to ask, or for some causes to deny, for example when the organization is out of credits or has reached a spend limit.

              - `version: number`

                format: int32

            - `BetaManagedAgentsAdvisor object`

              Platform advisor roster entry: a model the session's primary thread may consult mid-turn.

              - `type: "advisor"`

              - `model: string`

                The advisor model id.

        - `BetaManagedAgentsSessionMultiagent20261001 object`

          Resolved multiagent configuration with three members, as copied to the `session` at creation.

          - `type: "multiagent_20261001"`

          - `advisor: BetaManagedAgentsMultiagentAdvisor`

            Whether the session's primary thread can consult an advisor model.

            - `BetaManagedAgentsMultiagentAdvisorEnabled object`

              The session's primary thread can consult `model` mid-turn.

              - `type: "enabled"`

              - `model: string`

                The advisor model id.

            - `BetaManagedAgentsMultiagentAdvisorDisabled object`

              The agent has no advisor.

              - `type: "disabled"`

          - `subagents: BetaManagedAgentsSessionMultiagentSubagents`

            Whether the agent can spawn session threads.

            - `BetaManagedAgentsSessionMultiagentSubagentsEnabled object`

              The agent can spawn session threads.

              - `type: "enabled"`

              - `inline_agents: BetaManagedAgentsMultiagentInlineAgents`

                Whether the agent can define inline agents, which are not saved, when it spawns session threads.

                - `BetaManagedAgentsMultiagentInlineAgentsEnabled object`

                  The agent can define inline agents.

                  - `type: "enabled"`

                - `BetaManagedAgentsMultiagentInlineAgentsDisabled object`

                  The agent cannot define inline agents.

                  - `type: "disabled"`

              - `predefined_agents: array of BetaManagedAgentsSessionThreadAgent`

                Full `agent` definitions of the predefined agents, which are saved agents that this agent can spawn as session threads.

                - `type: "agent"`

                - `id: string`

                - `description: string or null`

                - `execution_identity: BetaManagedAgentsExecutionIdentity`

                  Execution principal snapshotted from the agent at session creation. Always present; `{"type": "service_account"}` when runs carry no customer-named principal.

                - `mcp_servers: array of BetaManagedAgentsMCPServerURLDefinition`

                - `model: BetaManagedAgentsModelConfig`

                  Model identifier and configuration.

                - `name: string`

                - `skills: array of BetaManagedAgentsAnthropicSkill or BetaManagedAgentsCustomSkill`

                - `system: string or null`

                - `tools: array of BetaManagedAgentsAgentToolset20260401 or BetaManagedAgentsMCPToolset or BetaManagedAgentsCustomTool`

                - `version: number`

                  format: int32

            - `BetaManagedAgentsMultiagentSubagentsDisabled object`

              The agent cannot spawn session threads.

              - `type: "disabled"`

          - `workflows: BetaManagedAgentsSessionMultiagentWorkflows`

            Whether the agent can start workflow runs.

            - `BetaManagedAgentsSessionMultiagentWorkflowsEnabled object`

              The agent can start workflow runs.

              - `type: "enabled"`

              - `inline_agents: BetaManagedAgentsMultiagentInlineAgents`

                Whether a run's plan can define inline agents, which are not saved.

              - `predefined_agents: array of BetaManagedAgentsSessionThreadAgent`

                Full `agent` definitions of the predefined agents, which are saved agents that a run's plan can use.

                - `type: "agent"`

                - `id: string`

                - `description: string or null`

                - `execution_identity: BetaManagedAgentsExecutionIdentity`

                  Execution principal snapshotted from the agent at session creation. Always present; `{"type": "service_account"}` when runs carry no customer-named principal.

                - `mcp_servers: array of BetaManagedAgentsMCPServerURLDefinition`

                - `model: BetaManagedAgentsModelConfig`

                  Model identifier and configuration.

                - `name: string`

                - `skills: array of BetaManagedAgentsAnthropicSkill or BetaManagedAgentsCustomSkill`

                - `system: string or null`

                - `tools: array of BetaManagedAgentsAgentToolset20260401 or BetaManagedAgentsMCPToolset or BetaManagedAgentsCustomTool`

                - `version: number`

                  format: int32

            - `BetaManagedAgentsMultiagentWorkflowsDisabled object`

              The agent cannot start workflow runs.

              - `type: "disabled"`

      - `name: string`

      - `skills: array of BetaManagedAgentsAnthropicSkill or BetaManagedAgentsCustomSkill`

        - `BetaManagedAgentsAnthropicSkill object`

          A resolved Anthropic-managed skill.

        - `BetaManagedAgentsCustomSkill object`

          A resolved user-created custom skill.

      - `system: string or null`

      - `tools: array of BetaManagedAgentsAgentToolset20260401 or BetaManagedAgentsMCPToolset or BetaManagedAgentsCustomTool`

        - `BetaManagedAgentsAgentToolset20260401 object`

        - `BetaManagedAgentsMCPToolset object`

        - `BetaManagedAgentsCustomTool object`

          A custom tool as returned in API responses.

      - `version: number`

        format: int32

    - `budget: optional BetaManagedAgentsBudgetLimit or null`

      The session's budget after the update: the new budget when set or replaced, or null when the update removed it. Present only when the update changed the budget.

      - `type: "limit"`

      - `max_list_cost: BetaMonetaryAmount`

        Maximum list cost the session may accrue. List price is used regardless of any negotiated discount, so the cap fires at or before the actual charge.

        - `amount: string`

          Amount in minor units of the currency, as an integer decimal string with no leading zeros: "2500" is $25.00 and "50" is fifty cents. A string rather than a number so no float rounding is ever applied.

          maxLength: 19, pattern: ^(0|[1-9]\d*)$

        - `currency: BetaCurrency`

          Uppercase ISO-4217 currency code. `USD` is the only currency currently supported; the accepted set is closed and grows only when a new currency is priced.

    - `metadata: optional map[string]`

      The session's full metadata bag after the update. Present when the update set non-empty metadata; absent when metadata was unchanged or cleared to empty.

    - `title: optional string or null`

      The session's new title. Present only when the update changed it.

  - `BetaManagedAgentsSystemMessageEvent object`

    A mid-conversation system message event. Carries system-role content that is appended to the session as a `role: "system"` turn.

    - `type: "system.message"`

    - `id: string`

      Unique identifier for this event.

    - `content: array of BetaManagedAgentsSystemContentBlock`

      System content blocks. Text-only.

      - `type: "text"`

      - `text: string`

        The text content.

        minLength: 1

    - `processed_at: optional string or null`

      Timestamp when this system message was processed.

      format: date-time

  - `BetaManagedAgentsSessionUsageEvent object`

    Periodic snapshot of the session's cumulative usage and tracked list cost.

    - `type: "session.usage"`

    - `id: string`

      Unique identifier for this event.

    - `processed_at: string`

      Timestamp when the snapshot was taken.

      format: date-time

    - `usage: BetaManagedAgentsSessionUsageSnapshot`

      The session's cumulative usage at the snapshot time.

      - `active_seconds: optional number`

        Cumulative time in seconds during which the session had at least one thread in running status. Overlapping activity from concurrent threads is counted once. This is the duration the session's runtime cost is priced on.

        format: double

      - `cache_creation: optional BetaManagedAgentsCacheCreationUsage`

        Tokens used to create prompt cache entries, broken down by cache TTL.

        - `ephemeral_1h_input_tokens: optional number`

          Tokens used to create 1-hour ephemeral cache entries.

          format: int64

        - `ephemeral_5m_input_tokens: optional number`

          Tokens used to create 5-minute ephemeral cache entries.

          format: int64

      - `cache_read_input_tokens: optional number`

        Total tokens read from prompt cache.

        format: int64

      - `input_tokens: optional number`

        Total input tokens consumed across all turns.

        format: int64

      - `list_cost: optional BetaMonetaryAmount`

        Cumulative list cost of the session across all turns, priced at public list rates.

      - `output_tokens: optional number`

        Total output tokens generated across all turns.

        format: int64

      - `server_tool_use: optional BetaManagedAgentsServerToolUsage`

        Cumulative server-executed tool usage across all turns.

        - `web_fetch_requests: optional number`

          Number of server-executed web fetch requests.

          format: int32

        - `web_search_requests: optional number`

          Number of server-executed web search requests.

          format: int32

    - `budget: optional BetaManagedAgentsBudgetLimit or null`

      The session's configured budget at the snapshot time, or null when the session has no budget.

  - `BetaManagedAgentsWorkflowRunCreatedEvent object`

    A workflow run was created. A workflow run is background work that the session's agent starts. Emitted once per run, before the run's other `workflow_run.*` events.

    - `type: "workflow_run.created"`

    - `id: string`

      Unique identifier for this event.

    - `description: string or null`

      Description that the agent gave the run, passed on as written, or `null` if it gave none.

    - `name: string`

      Name that the agent gave the run, passed on as written, or a name that the server assigned.

    - `phases: array of BetaManagedAgentsWorkflowRunPhase`

      The phases that the run's plan declares, in the plan's order. Can be empty.

      - `id: string`

        Unique identifier for the phase.

      - `description: string or null`

        Description that the agent gave the phase, passed on as written, or `null` if it gave none.

      - `name: string`

        Name that the agent gave the phase, passed on as written.

    - `processed_at: string`

      Timestamp when this event was processed.

      format: date-time

    - `workflow_run_id: string`

      Identifier of the run. The same value is on all of the run's `workflow_run.*` events.

  - `BetaManagedAgentsWorkflowRunStatusEndedEvent object`

    A workflow run ended. Emitted once per run, as the last of the run's `workflow_run.*` events.

    - `type: "workflow_run.status_ended"`

    - `id: string`

      Unique identifier for this event.

    - `processed_at: string`

      Timestamp when this event was processed.

      format: date-time

    - `result: BetaManagedAgentsWorkflowRunResult`

      How the run ended.

      - `BetaManagedAgentsWorkflowRunResultCompleted object`

        The run's plan, a program that the agent wrote, finished. This does not say whether the work succeeded.

        - `type: "completed"`

      - `BetaManagedAgentsWorkflowRunResultErrorObject object`

        The run failed or reached its time limit.

        - `type: "error"`

        - `error: BetaManagedAgentsWorkflowRunErrorObject`

          Why the run did not finish.

          - `BetaManagedAgentsTimeoutWorkflowRunErrorObject object`

            The run reached its time limit.

            - `type: "timeout_error"`

            - `message: string`

              Short explanation written by the server. It never contains content from the run or its agents.

          - `BetaManagedAgentsProgramWorkflowRunErrorObject object`

            The plan, a program that the agent wrote, failed, or the server refused it.

            - `type: "program_error"`

            - `message: string`

              Short explanation written by the server. It never contains content from the run or its agents.

          - `BetaManagedAgentsUnknownWorkflowRunErrorObject object`

            A failure that has no type of its own.

            - `type: "unknown_error"`

            - `message: string`

              Short explanation written by the server. It never contains content from the run or its agents.

          - `BetaManagedAgentsThreadLimitWorkflowRunErrorObject object`

            The run exceeded the limit on the number of threads that a run can create.

            - `type: "thread_limit_error"`

            - `message: string`

              Short explanation written by the server. It never contains content from the run or its agents.

          - `BetaManagedAgentsMaxWorkflowRunsWorkflowRunErrorObject object`

            No run was created, because the session was at its limit of open workflow runs, which are runs that have not ended. Only `workflow_run.error` carries this type.

            - `type: "max_workflow_runs_error"`

            - `message: string`

              Short explanation written by the server. It never contains content from the run or its agents.

      - `BetaManagedAgentsWorkflowRunResultStopped object`

        The agent stopped the run.

        - `type: "stopped"`

    - `workflow_run_id: string`

      Identifier of the run. The same value is on all of the run's `workflow_run.*` events.

  - `BetaManagedAgentsWorkflowRunPhaseStartedEvent object`

    A workflow run's plan entered a phase.

    - `type: "workflow_run.phase_started"`

    - `id: string`

      Unique identifier for this event.

    - `processed_at: string`

      Timestamp when this event was processed.

      format: date-time

    - `workflow_run_id: string`

      Identifier of the run. The same value is on all of the run's `workflow_run.*` events.

    - `workflow_run_phase_id: string`

      Identifier of the phase, as in `phases` on the run's `workflow_run.created` event.

  - `BetaManagedAgentsWorkflowRunPhaseEndedEvent object`

    A workflow run's plan left a phase, or the run's end closed it. Emitted once for every `workflow_run.phase_started` event, before the run's `workflow_run.status_ended` event. The event does not say whether the plan finished the phase's work, or why it left.

    - `type: "workflow_run.phase_ended"`

    - `id: string`

      Unique identifier for this event.

    - `phase_started_id: string`

      Identifier of the `workflow_run.phase_started` event that opened the phase.

    - `processed_at: string`

      Timestamp when this event was processed.

      format: date-time

    - `workflow_run_id: string`

      Identifier of the run. The same value is on all of the run's `workflow_run.*` events.

    - `workflow_run_phase_id: string`

      Identifier of the phase, as in `phases` on the run's `workflow_run.created` event.

  - `BetaManagedAgentsWorkflowRunStatusRunningEvent object`

    A workflow run is running. Emitted when the run starts to execute, and each time it resumes after being idle. A run that starts idle emits `workflow_run.status_idle` first.

    - `type: "workflow_run.status_running"`

    - `id: string`

      Unique identifier for this event.

    - `processed_at: string`

      Timestamp when this event was processed.

      format: date-time

    - `workflow_run_id: string`

      Identifier of the run. The same value is on all of the run's `workflow_run.*` events.

  - `BetaManagedAgentsWorkflowRunStatusIdleEvent object`

    A workflow run is idle. Emitted each time the run goes idle, whatever the cause. If the run ends while idle, no `workflow_run.status_running` comes between this event and its `workflow_run.status_ended`.

    - `type: "workflow_run.status_idle"`

    - `id: string`

      Unique identifier for this event.

    - `processed_at: string`

      Timestamp when this event was processed.

      format: date-time

    - `workflow_run_id: string`

      Identifier of the run. The same value is on all of the run's `workflow_run.*` events.

  - `BetaManagedAgentsWorkflowRunErrorEvent object`

    A workflow run met an error, or an error kept a run from being created. A run that ends with a `result.type` of `error` emits this event before its `workflow_run.status_ended`, with the same `error`.

    - `type: "workflow_run.error"`

    - `id: string`

      Unique identifier for this event.

    - `error: BetaManagedAgentsWorkflowRunErrorObject`

      Why the run did not finish, or was not created.

    - `processed_at: string`

      Timestamp when this event was processed.

      format: date-time

    - `workflow_run_id: string or null`

      Identifier of the run that met the error, or `null` when the error kept a run from being created.

- `next_page: optional string or null`

  Opaque cursor for the next page. Null when no more results.

## Example

```bash
curl https://api.anthropic.com/v1/sessions/$SESSION_ID/threads/$THREAD_ID/events \
    -H 'anthropic-version: 2026-10-21' \
    -H 'anthropic-beta: managed-agents-2026-04-01' \
    -H "Authorization: Bearer $ANTHROPIC_API_KEY"
```

### Response (200)

```json
{
  "data": [
    {
      "id": "sevt_011CZkZGPp1iBcp4kaQSihUm",
      "content": [
        {
          "text": "Where is my order #1234?",
          "type": "text"
        }
      ],
      "type": "user.message",
      "processed_at": "2026-03-15T10:00:00Z"
    },
    {
      "id": "sevt_011CZkZHPq1jCdq5mbRTjiVn",
      "content": [
        {
          "text": "Let me look up order #1234 for you.",
          "type": "text"
        }
      ],
      "processed_at": "2026-03-15T10:00:00Z",
      "type": "agent.message"
    }
  ],
  "next_page": "page_MjAyNS0wNS0xNFQwMDowMDowMFo="
}
```

## Example (Claude Platform on AWS)

```bash
curl https://aws-external-anthropic.$AWS_REGION.api.aws/v1/sessions/$SESSION_ID/threads/$THREAD_ID/events \
    -H 'anthropic-version: 2026-10-21' \
    -H 'anthropic-beta: managed-agents-2026-04-01' \
    --aws-sigv4 "aws:amz:$AWS_REGION:aws-external-anthropic" \
    --user "$AWS_ACCESS_KEY_ID:$AWS_SECRET_ACCESS_KEY" \
    -H "x-amz-security-token: $AWS_SESSION_TOKEN" \
    -H "anthropic-workspace-id: $ANTHROPIC_AWS_WORKSPACE_ID"
```

## Example (Google Cloud, Anthropic managed)

```bash
curl https://claude.googleapis.com/v1/projects/$ANTHROPIC_GOOGLE_CLOUD_PROJECT/locations/global/workspaces/$ANTHROPIC_GOOGLE_CLOUD_WORKSPACE_ID/invoke/v1/sessions/$SESSION_ID/threads/$THREAD_ID/events \
    -H 'anthropic-version: 2026-10-21' \
    -H 'anthropic-beta: managed-agents-2026-04-01' \
    -H "Authorization: Bearer $(gcloud auth application-default print-access-token)"
```