---
title: List Session Threads (Amazon Bedrock)
url: https://platform.claude.com/docs/en/api/beta/bedrock/sessions/threads/list
---

# List Session Threads (Amazon Bedrock)

**GET** `/anthropic/v1/sessions/{session_id}/threads`

List Session Threads

## Path parameters

- `session_id: string`

  Session ID to list threads for.

## Query parameters

- `limit: optional number`

  Maximum results per page, from 1 to 1000. The default is not fixed, so send this field if you need a known page size.

  format: int32, maximum: 1000

- `page: optional string`

  Opaque pagination cursor from a previous response's `next_page`. Forward-only.

## Headers

- `"anthropic-version": optional string`

  The version of the Claude API you want to use.

  Read more about versioning and our version history [here](https://platform.claude.com/docs/en/api/versioning?sdk=http).

- `"anthropic-beta": optional array of AnthropicBeta`

  This endpoint is in beta: requests must send `managed-agents-2026-04-01` in this header.

  - `string`

  - `"computer-use-2024-10-22"`

  - `"computer-use-2025-01-24"`

  - `"output-128k-2025-02-19"`

  - `"mcp-client-2025-04-04"`

  - `"mcp-client-2025-11-20"`

  - `"dev-full-thinking-2025-05-14"`

  - `"interleaved-thinking-2025-05-14"`

  - `"code-execution-2025-05-22"`

  - `"context-1m-2025-08-07"`

  - `"context-management-2025-06-27"`

  - `"model-context-window-exceeded-2025-08-26"`

  - `"fast-mode-2026-02-01"`

  - `"output-300k-2026-03-24"`

  - `"user-profiles-2026-03-24"`

  - `"user-profiles-2026-08-18"`

  - `"user-profiles-2026-09-04"`

  - `"advisor-tool-2026-03-01"`

  - `"managed-agents-2026-04-01"`

  - `"dreaming-2026-04-21"`

  - `"thinking-token-count-2026-05-13"`

  - `"server-side-fallback-2026-06-01"`

  - `"server-side-fallback-2026-07-01"`

  - `"fallback-credit-2026-06-01"`

  - `"fallback-credit-2026-07-01"`

  - `"agent-memory-2026-07-22"`

  - `"mid-conversation-tool-changes-2026-07-01"`

  - `"compact-2026-01-12"`

  - `"computer-use-2025-11-24"`

  - `"mcp-tunnels-2026-06-22"`

  - `"structured-outputs-2025-11-13"`

  - `"task-budgets-2026-03-13"`

  - `"thinking-display-updates-2026-08-18"`

  - `"mid-conversation-output-config-2026-07-01"`

  - `"thinking-binding-controls-2026-08-01"`

  - `"mid-conversation-system-clear-at-2026-08-21"`

  - `"compact-2026-09-04"`

  - `"inline-tools-2026-09-15"`

  - `"mcp-client-2026-09-15"`

  - `"ce-plugins-2026-09-01"`

  - `"spend-limit-reads-2026-09-26"`

  - `"telemetry-destinations-2026-08-11"`

  - `"webhooks-2026-10-07"`

  - `"admin-user-sign-out-2026-10-08"`

  - `"message-threads-2026-08-12"`

  - `"analytics-usage-cost-2026-08-24"`

  - `"experimental-claude-tag-2026-10-21"`

  - `"admin-ip-allowlist-2026-10-22"`

  - `"ce-claude-code-managed-settings-2026-10-06"`

  - `"ce-connectors-2026-09-16"`

  - `"ce-project-tags-2026-10-09"`

  - `"efs-2026-10-01"`

  - `"google-managed-data-controls-2026-09-01"`

  - `"mcp-client-2026-11-21"`

  - `"platform-efs-attestation-2026-11-05"`

  - `"resumption-2026-10-08"`

  - `"thinking-display-titles-2026-12-01"`

  - `"user-profiles-billing-2026-10-01"`

## Returns

- `data: array of BetaManagedAgentsBedrockSessionThread`

  Threads in the session, primary first then children in spawn order.

  - `type: "session_thread"`

  - `id: string`

    Unique identifier for this thread.

    pattern: ^sthr_(local_)?01[1-9A-HJ-NP-Za-km-z]{22}$

  - `agent: BetaManagedAgentsBedrockSessionThreadAgentEntry`

    Resolved agent definition for this thread. Snapshot of the agent at thread creation time.

    - `BetaManagedAgentsBedrockSessionThreadAgent object`

      Resolved `agent` definition for a single `session_thread` on Amazon Bedrock. Snapshot of the agent at thread creation time. The multiagent roster is not repeated here; read it from the session's `agent`.

      - `type: "agent"`

      - `id: string`

        Unique identifier of the agent.

      - `description: string or null`

        Description of what the agent does. Null if unset.

      - `mcp_servers: array of BetaManagedAgentsGatewayMCPServer`

        MCP servers the agent connects to.

        - `BetaManagedAgentsAWSAgentCoreGatewayMCPServer object`

          MCP server connection through an Amazon Bedrock AgentCore gateway as returned in API responses.

          - `type: "aws_agentcore_gateway"`

          - `gateway_arn: string`

            ARN of the gateway.

          - `name: string`

            Unique name of this server, referenced by mcp_toolset configurations.

      - `model: BetaManagedAgentsModelConfig`

        Model the agent uses.

        - `id: BetaManagedAgentsModel`

          The model that will power your agent.

          See [models](https://docs.anthropic.com/en/docs/models-overview) for additional details and options.

          - `"claude-opus-5-6"`

            Powerful intelligence for coding, knowledge work, and long-running agents

          - `"claude-sonnet-5-6"`

            Efficient model for coding and agents

          - `"claude-fable-5-2"`

            Built for the most ambitious work in coding, enterprise workflows, and the sciences

          - `"claude-haiku-5-5"`

            Fastest model for high-volume, real-time tasks

          - `"claude-sonnet-5-5"`

            Efficient model for coding and agents

          - `"claude-opus-5-5"`

            Powerful intelligence for coding, knowledge work, and long-running agents

          - `"claude-fable-5-1"`

            Frontier intelligence for ambitious tasks across coding, scientific discovery, and enterprise workflows

          - `"claude-sonnet-5"`

            Efficient model for coding and agents

          - `"claude-fable-5"`

            Next generation of intelligence for the hardest knowledge work and coding problems

          - `"claude-opus-5"`

            Powerful intelligence for long-running agents and coding

          - `"claude-opus-4-8"`

            Powerful intelligence for long-running agents and coding

          - `"claude-opus-4-7"`

            Powerful intelligence for long-running agents and coding

          - `"claude-opus-4-6"`

            Powerful intelligence for long-running agents and coding

          - `"claude-sonnet-4-6"`

            Best combination of speed and intelligence

          - `"claude-haiku-4-5"`

          - `"claude-haiku-4-5-20251001"`

          - `"claude-opus-4-5"`

            **Deprecated**: Will reach end-of-life on January 22, 2027. Please migrate to claude-opus-5-5. Visit https://docs.anthropic.com/en/docs/resources/model-deprecations for more information.

            Powerful intelligence for long-running agents and coding

          - `"claude-opus-4-5-20251101"`

            **Deprecated**: Will reach end-of-life on January 22, 2027. Please migrate to claude-opus-5-5. Visit https://docs.anthropic.com/en/docs/resources/model-deprecations for more information.

            Powerful intelligence for long-running agents and coding

          - `string`

        - `effort: optional BetaManagedAgentsEffortLow or BetaManagedAgentsEffortMedium or BetaManagedAgentsEffortHigh or 2 more`

          How hard Claude works on each inference call. One of `low`, `medium`, `high`, `xhigh`, `max`. Always present; resolved to the per-model default at save time when not supplied.

          - `BetaManagedAgentsEffortLow object`

            Low effort. Favors latency over reasoning depth.

            - `type: "low"`

          - `BetaManagedAgentsEffortMedium object`

            Medium effort. Balances latency and reasoning depth.

            - `type: "medium"`

          - `BetaManagedAgentsEffortHigh object`

            High effort. Favors reasoning depth.

            - `type: "high"`

          - `BetaManagedAgentsEffortXHigh object`

            Extra-high effort. Not all models accept this level.

            - `type: "xhigh"`

          - `BetaManagedAgentsEffortMax object`

            Maximum effort. Favors reasoning depth over latency.

            - `type: "max"`

        - `inference_geo: optional string`

          Geographic region for model inference. When unset, requests fall through to the workspace's default_inference_geo.

        - `speed: optional "standard" or "fast"`

          Inference speed mode. `fast` provides significantly faster output token generation at premium pricing. Defaults to `standard`. Not all models support `fast`; invalid combinations are rejected at create time.

          - `"standard"`

          - `"fast"`

      - `name: string`

        Human-readable name of the agent.

      - `skills: array of BetaManagedAgentsSandboxSkill`

        Folders of skills available to the agent, with `{session_id}` filled in.

        - `BetaManagedAgentsSandboxPathSkill object`

          A folder in the session's sandbox that contains skills, as returned in API responses.

          - `type: "sandbox_path"`

          - `path: string`

            Absolute path of the folder.

        - `BetaManagedAgentsS3MountSkill object`

          An S3 folder that contains skills, as returned in API responses.

          - `type: "s3_mount"`

          - `mount_path: string`

            Where the folder is mounted in the sandbox.

          - `region: string`

            AWS Region of the bucket.

          - `s3_uri: string`

            The S3 folder, with exactly one trailing `/`. `{session_id}` is returned as written.

      - `system: string or null`

        System prompt. Null if unset.

      - `tools: array of BetaManagedAgentsBedrockAgentTool`

        Tool configurations available to the agent.

        - `BetaManagedAgentsAgentToolset20260401 object`

          - `type: "agent_toolset_20260401"`

          - `configs: array of BetaManagedAgentsAgentToolConfig`

            - `BetaManagedAgentsBashToolConfig object`

              Configuration for the bash tool.

              - `type: "bash"`

              - `enabled: boolean`

              - `name: "bash"`

              - `permission_policy: BetaManagedAgentsAlwaysAllowPolicy or BetaManagedAgentsAlwaysAskPolicy or BetaManagedAgentsAutoPolicy`

                Permission policy for tool execution.

                - `BetaManagedAgentsAlwaysAllowPolicy object`

                  Tool calls are automatically approved without user confirmation.

                  - `type: "always_allow"`

                - `BetaManagedAgentsAlwaysAskPolicy object`

                  Tool calls require user confirmation before execution.

                  - `type: "always_ask"`

                - `BetaManagedAgentsAutoPolicy object`

                  The server decides each tool call individually: it judges, from the tool, its input, and the session content so far, whether the call is safe to execute or high-risk, and evaluates it to allow when judged safe and to deny when judged high-risk. A call the server cannot reach a judgement on evaluates to ask, or for some causes to deny, for example when the organization is out of credits or has reached a spend limit.

                  - `type: "auto"`

            - `BetaManagedAgentsEditToolConfig object`

              Configuration for the edit tool.

              - `type: "edit"`

              - `enabled: boolean`

              - `name: "edit"`

              - `permission_policy: BetaManagedAgentsAlwaysAllowPolicy or BetaManagedAgentsAlwaysAskPolicy or BetaManagedAgentsAutoPolicy`

                Permission policy for tool execution.

                - `BetaManagedAgentsAlwaysAllowPolicy object`

                  Tool calls are automatically approved without user confirmation.

                - `BetaManagedAgentsAlwaysAskPolicy object`

                  Tool calls require user confirmation before execution.

                - `BetaManagedAgentsAutoPolicy object`

                  The server decides each tool call individually: it judges, from the tool, its input, and the session content so far, whether the call is safe to execute or high-risk, and evaluates it to allow when judged safe and to deny when judged high-risk. A call the server cannot reach a judgement on evaluates to ask, or for some causes to deny, for example when the organization is out of credits or has reached a spend limit.

            - `BetaManagedAgentsReadToolConfig object`

              Configuration for the read tool.

              - `type: "read"`

              - `enabled: boolean`

              - `name: "read"`

              - `permission_policy: BetaManagedAgentsAlwaysAllowPolicy or BetaManagedAgentsAlwaysAskPolicy or BetaManagedAgentsAutoPolicy`

                Permission policy for tool execution.

                - `BetaManagedAgentsAlwaysAllowPolicy object`

                  Tool calls are automatically approved without user confirmation.

                - `BetaManagedAgentsAlwaysAskPolicy object`

                  Tool calls require user confirmation before execution.

                - `BetaManagedAgentsAutoPolicy object`

                  The server decides each tool call individually: it judges, from the tool, its input, and the session content so far, whether the call is safe to execute or high-risk, and evaluates it to allow when judged safe and to deny when judged high-risk. A call the server cannot reach a judgement on evaluates to ask, or for some causes to deny, for example when the organization is out of credits or has reached a spend limit.

            - `BetaManagedAgentsWriteToolConfig object`

              Configuration for the write tool.

              - `type: "write"`

              - `enabled: boolean`

              - `name: "write"`

              - `permission_policy: BetaManagedAgentsAlwaysAllowPolicy or BetaManagedAgentsAlwaysAskPolicy or BetaManagedAgentsAutoPolicy`

                Permission policy for tool execution.

                - `BetaManagedAgentsAlwaysAllowPolicy object`

                  Tool calls are automatically approved without user confirmation.

                - `BetaManagedAgentsAlwaysAskPolicy object`

                  Tool calls require user confirmation before execution.

                - `BetaManagedAgentsAutoPolicy object`

                  The server decides each tool call individually: it judges, from the tool, its input, and the session content so far, whether the call is safe to execute or high-risk, and evaluates it to allow when judged safe and to deny when judged high-risk. A call the server cannot reach a judgement on evaluates to ask, or for some causes to deny, for example when the organization is out of credits or has reached a spend limit.

            - `BetaManagedAgentsGlobToolConfig object`

              Configuration for the glob tool.

              - `type: "glob"`

              - `enabled: boolean`

              - `name: "glob"`

              - `permission_policy: BetaManagedAgentsAlwaysAllowPolicy or BetaManagedAgentsAlwaysAskPolicy or BetaManagedAgentsAutoPolicy`

                Permission policy for tool execution.

                - `BetaManagedAgentsAlwaysAllowPolicy object`

                  Tool calls are automatically approved without user confirmation.

                - `BetaManagedAgentsAlwaysAskPolicy object`

                  Tool calls require user confirmation before execution.

                - `BetaManagedAgentsAutoPolicy object`

                  The server decides each tool call individually: it judges, from the tool, its input, and the session content so far, whether the call is safe to execute or high-risk, and evaluates it to allow when judged safe and to deny when judged high-risk. A call the server cannot reach a judgement on evaluates to ask, or for some causes to deny, for example when the organization is out of credits or has reached a spend limit.

            - `BetaManagedAgentsGrepToolConfig object`

              Configuration for the grep tool.

              - `type: "grep"`

              - `enabled: boolean`

              - `name: "grep"`

              - `permission_policy: BetaManagedAgentsAlwaysAllowPolicy or BetaManagedAgentsAlwaysAskPolicy or BetaManagedAgentsAutoPolicy`

                Permission policy for tool execution.

                - `BetaManagedAgentsAlwaysAllowPolicy object`

                  Tool calls are automatically approved without user confirmation.

                - `BetaManagedAgentsAlwaysAskPolicy object`

                  Tool calls require user confirmation before execution.

                - `BetaManagedAgentsAutoPolicy object`

                  The server decides each tool call individually: it judges, from the tool, its input, and the session content so far, whether the call is safe to execute or high-risk, and evaluates it to allow when judged safe and to deny when judged high-risk. A call the server cannot reach a judgement on evaluates to ask, or for some causes to deny, for example when the organization is out of credits or has reached a spend limit.

            - `BetaManagedAgentsWebFetchToolConfig object`

              Configuration for the web_fetch tool.

              - `type: "web_fetch"`

              - `enabled: boolean`

              - `name: "web_fetch"`

              - `permission_policy: BetaManagedAgentsAlwaysAllowPolicy or BetaManagedAgentsAlwaysAskPolicy or BetaManagedAgentsAutoPolicy`

                Permission policy for tool execution.

                - `BetaManagedAgentsAlwaysAllowPolicy object`

                  Tool calls are automatically approved without user confirmation.

                - `BetaManagedAgentsAlwaysAskPolicy object`

                  Tool calls require user confirmation before execution.

                - `BetaManagedAgentsAutoPolicy object`

                  The server decides each tool call individually: it judges, from the tool, its input, and the session content so far, whether the call is safe to execute or high-risk, and evaluates it to allow when judged safe and to deny when judged high-risk. A call the server cannot reach a judgement on evaluates to ask, or for some causes to deny, for example when the organization is out of credits or has reached a spend limit.

              - `url_sources: BetaManagedAgentsWebFetchURLSources or null`

                Which sources contribute URLs the tool may fetch, always in the object form. Null when not set, which allows every source.

                - `client_tool_results: BetaManagedAgentsWebFetchURLSourceToolFilter or null`

                  Which custom tools' results contribute URLs that may be fetched. Null when not set, which allows every custom tool's results.

                  - `BetaManagedAgentsWebFetchURLSourceAll object`

                    Every URL from this source may be fetched. This is the default.

                    - `type: "all"`

                  - `BetaManagedAgentsWebFetchURLSourceNone object`

                    This source contributes no URLs that may be fetched.

                    - `type: "none"`

                  - `BetaManagedAgentsWebFetchURLSourceOnly object`

                    Only the named tools' results contribute URLs that may be fetched.

                    - `type: "only"`

                    - `tools: array of BetaManagedAgentsWebFetchURLSourceToolReference`

                      The tools whose results contribute. Between 1 and 128 entries, each with a different name. An empty list is rejected; use "none" to allow no tool's results.

                      - `type: "tool_reference"`

                        Must be "tool_reference".

                      - `name: string`

                        Name of the tool. Compared exactly, so upper and lower case letters are different.

                        minLength: 1, maxLength: 128

                  - `BetaManagedAgentsWebFetchURLSourceExcept object`

                    Every tool's results contribute URLs that may be fetched, except the named tools' results.

                    - `type: "except"`

                    - `tools: array of BetaManagedAgentsWebFetchURLSourceToolReference`

                      The tools whose results do not contribute. Between 1 and 128 entries, each with a different name. An empty list is rejected; use "all" to leave out no tool's results.

                      - `type: "tool_reference"`

                        Must be "tool_reference".

                      - `name: string`

                        Name of the tool. Compared exactly, so upper and lower case letters are different.

                        minLength: 1, maxLength: 128

                - `server_tool_results: BetaManagedAgentsWebFetchURLSourceToolFilter or null`

                  Which of the web_search and web_fetch tools' results contribute URLs that may be fetched. Null when not set, which allows both.

                - `user_input: BetaManagedAgentsWebFetchURLSourceUserInput or null`

                  Whether URLs in the text of user messages may be fetched. Null when not set, which allows them.

                  - `BetaManagedAgentsWebFetchURLSourceAll object`

                    Every URL from this source may be fetched. This is the default.

                  - `BetaManagedAgentsWebFetchURLSourceNone object`

                    This source contributes no URLs that may be fetched.

              - `allowed_domains: optional array of string`

              - `blocked_domains: optional array of string`

              - `max_content_tokens: optional number or null`

                format: int32

            - `BetaManagedAgentsWebSearchToolConfig object`

              Configuration for the web_search tool.

              - `type: "web_search"`

              - `enabled: boolean`

              - `name: "web_search"`

              - `permission_policy: BetaManagedAgentsAlwaysAllowPolicy or BetaManagedAgentsAlwaysAskPolicy or BetaManagedAgentsAutoPolicy`

                Permission policy for tool execution.

                - `BetaManagedAgentsAlwaysAllowPolicy object`

                  Tool calls are automatically approved without user confirmation.

                - `BetaManagedAgentsAlwaysAskPolicy object`

                  Tool calls require user confirmation before execution.

                - `BetaManagedAgentsAutoPolicy object`

                  The server decides each tool call individually: it judges, from the tool, its input, and the session content so far, whether the call is safe to execute or high-risk, and evaluates it to allow when judged safe and to deny when judged high-risk. A call the server cannot reach a judgement on evaluates to ask, or for some causes to deny, for example when the organization is out of credits or has reached a spend limit.

              - `allowed_domains: optional array of string`

              - `blocked_domains: optional array of string`

              - `user_location: optional BetaManagedAgentsUserLocation or null`

                Approximate user location for search result localization.

                - `type: "approximate"`

                  Location precision. Only "approximate" is supported.

                - `city: optional string or null`

                  City name.

                  minLength: 1, maxLength: 255

                - `country: optional string or null`

                  Two-letter ISO 3166-1 country code, uppercase.

                  pattern: ^[A-Z]{2}$

                - `region: optional string or null`

                  Region or state name.

                  minLength: 1, maxLength: 255

                - `timezone: optional string or null`

                  IANA timezone identifier, e.g. "America/Los_Angeles".

                  minLength: 1, maxLength: 255

          - `default_config: BetaManagedAgentsAgentToolsetDefaultConfig`

            Resolved default configuration for agent tools.

            - `enabled: boolean`

            - `permission_policy: BetaManagedAgentsAlwaysAllowPolicy or BetaManagedAgentsAlwaysAskPolicy or BetaManagedAgentsAutoPolicy`

              Permission policy for tool execution.

              - `BetaManagedAgentsAlwaysAllowPolicy object`

                Tool calls are automatically approved without user confirmation.

              - `BetaManagedAgentsAlwaysAskPolicy object`

                Tool calls require user confirmation before execution.

              - `BetaManagedAgentsAutoPolicy object`

                The server decides each tool call individually: it judges, from the tool, its input, and the session content so far, whether the call is safe to execute or high-risk, and evaluates it to allow when judged safe and to deny when judged high-risk. A call the server cannot reach a judgement on evaluates to ask, or for some causes to deny, for example when the organization is out of credits or has reached a spend limit.

        - `BetaManagedAgentsMCPToolset object`

          - `type: "mcp_toolset"`

          - `configs: array of BetaManagedAgentsMCPToolConfig`

            - `enabled: boolean`

            - `name: string`

            - `permission_policy: BetaManagedAgentsAlwaysAllowPolicy or BetaManagedAgentsAlwaysAskPolicy or BetaManagedAgentsAutoPolicy`

              Permission policy for tool execution.

              - `BetaManagedAgentsAlwaysAllowPolicy object`

                Tool calls are automatically approved without user confirmation.

              - `BetaManagedAgentsAlwaysAskPolicy object`

                Tool calls require user confirmation before execution.

              - `BetaManagedAgentsAutoPolicy object`

                The server decides each tool call individually: it judges, from the tool, its input, and the session content so far, whether the call is safe to execute or high-risk, and evaluates it to allow when judged safe and to deny when judged high-risk. A call the server cannot reach a judgement on evaluates to ask, or for some causes to deny, for example when the organization is out of credits or has reached a spend limit.

          - `default_config: BetaManagedAgentsMCPToolsetDefaultConfig`

            Resolved default configuration for all tools from an MCP server.

            - `enabled: boolean`

            - `permission_policy: BetaManagedAgentsAlwaysAllowPolicy or BetaManagedAgentsAlwaysAskPolicy or BetaManagedAgentsAutoPolicy`

              Permission policy for tool execution.

              - `BetaManagedAgentsAlwaysAllowPolicy object`

                Tool calls are automatically approved without user confirmation.

              - `BetaManagedAgentsAlwaysAskPolicy object`

                Tool calls require user confirmation before execution.

              - `BetaManagedAgentsAutoPolicy object`

                The server decides each tool call individually: it judges, from the tool, its input, and the session content so far, whether the call is safe to execute or high-risk, and evaluates it to allow when judged safe and to deny when judged high-risk. A call the server cannot reach a judgement on evaluates to ask, or for some causes to deny, for example when the organization is out of credits or has reached a spend limit.

          - `mcp_server_name: string`

        - `BetaManagedAgentsCustomTool object`

          A custom tool as returned in API responses.

          - `type: "custom"`

          - `description: string`

          - `input_schema: BetaManagedAgentsCustomToolInputSchema`

            JSON Schema for custom tool input parameters.

            - `type: "object"`

            - `properties: optional map[unknown] or null`

            - `required: optional array of string or null`

          - `name: string`

          - `permission_policy: optional BetaManagedAgentsAlwaysAllowPolicy or BetaManagedAgentsAlwaysAskPolicy or BetaManagedAgentsAutoPolicy`

            Permission policy for this tool. Can be absent when none was set, which means always_allow.

            - `BetaManagedAgentsAlwaysAllowPolicy object`

              Tool calls are automatically approved without user confirmation.

            - `BetaManagedAgentsAlwaysAskPolicy object`

              Tool calls require user confirmation before execution.

            - `BetaManagedAgentsAutoPolicy object`

              The server decides each tool call individually: it judges, from the tool, its input, and the session content so far, whether the call is safe to execute or high-risk, and evaluates it to allow when judged safe and to deny when judged high-risk. A call the server cannot reach a judgement on evaluates to ask, or for some causes to deny, for example when the organization is out of credits or has reached a spend limit.

        - `BetaManagedAgentsMemoryToolset20261030 object`

          The memory toolset of an agent, with every default filled in.

          - `type: "memory_toolset_20261030"`

          - `configs: array of BetaManagedAgentsMemoryToolConfig`

            The entries the request sent, in its order. Empty if it sent none.

            - `type: BetaManagedAgentsMemoryToolName`

              The same value as `name`.

              - `"memory_list"`

              - `"memory_read"`

              - `"memory_search"`

              - `"memory_write"`

              - `"memory_str_replace"`

              - `"memory_append"`

              - `"memory_delete"`

            - `enabled: boolean`

            - `name: BetaManagedAgentsMemoryToolName`

              Memory tool identifier. `memory_list`, `memory_read` and `memory_search` read. `memory_write`, `memory_str_replace`, `memory_append` and `memory_delete` write.

            - `permission_policy: BetaManagedAgentsAlwaysAllowPolicy or BetaManagedAgentsAlwaysAskPolicy or BetaManagedAgentsAutoPolicy`

              Permission policy for tool execution.

              - `BetaManagedAgentsAlwaysAllowPolicy object`

                Tool calls are automatically approved without user confirmation.

              - `BetaManagedAgentsAlwaysAskPolicy object`

                Tool calls require user confirmation before execution.

              - `BetaManagedAgentsAutoPolicy object`

                The server decides each tool call individually: it judges, from the tool, its input, and the session content so far, whether the call is safe to execute or high-risk, and evaluates it to allow when judged safe and to deny when judged high-risk. A call the server cannot reach a judgement on evaluates to ask, or for some causes to deny, for example when the organization is out of credits or has reached a spend limit.

          - `default_config: BetaManagedAgentsAgentToolsetDefaultConfig`

            Resolved default configuration for agent tools.

      - `version: number`

        Version of the agent the snapshot was taken from.

        format: int32

  - `archived_at: string or null`

    When the thread was archived. Null if not archived.

    format: date-time

  - `created_at: string`

    When the thread was created.

    format: date-time

  - `parent_thread_id: string or null`

    Parent thread that spawned this thread. Null for the primary thread.

    pattern: ^sthr_(local_)?01[1-9A-HJ-NP-Za-km-z]{22}$

  - `session_id: string`

    The session this thread belongs to.

  - `stats: BetaManagedAgentsSessionThreadStats or null`

    Timing statistics for this thread. Null until the thread first runs.

    - `active_seconds: optional number`

      Cumulative time in seconds the thread spent actively running. Excludes idle time.

      format: double

    - `duration_seconds: optional number`

      Elapsed time since thread creation in seconds. For archived threads, frozen at the final update.

      format: double

    - `startup_seconds: optional number`

      Time in seconds for the thread to begin running. Zero for child threads, which start immediately.

      format: double

  - `status: BetaManagedAgentsSessionThreadStatus`

    Current execution status of the thread.

    - `"running"`

    - `"idle"`

    - `"rescheduling"`

    - `"terminated"`

  - `updated_at: string`

    When the thread was last updated.

    format: date-time

  - `usage: BetaManagedAgentsSessionThreadUsage or null`

    Cumulative token usage for this thread. Null until the thread first runs.

    - `active_seconds: optional number`

      Cumulative time in seconds this thread spent in running status. Equal to `stats.active_seconds`; surfaced here so a thread's usage carries every quantity its cost is priced on.

      format: double

    - `cache_creation: optional BetaManagedAgentsCacheCreationUsage`

      Tokens used to create prompt cache entries, broken down by cache TTL.

      - `ephemeral_1h_input_tokens: optional number`

        Tokens used to create 1-hour ephemeral cache entries.

        format: int64

      - `ephemeral_5m_input_tokens: optional number`

        Tokens used to create 5-minute ephemeral cache entries.

        format: int64

    - `cache_read_input_tokens: optional number`

      Total tokens read from prompt cache.

      format: int64

    - `input_tokens: optional number`

      Total input tokens consumed across all turns.

      format: int64

    - `list_cost: optional BetaMonetaryAmount or null`

      Cumulative list cost of this thread across all turns, priced at public list rates. Absent until cost tracking is available for the thread. Each figure is rounded to the nearest cent independently and the session's aggregate `usage.list_cost` additionally includes session runtime, so per-thread costs do not sum exactly to the session figure; the session figure is authoritative and is what a budget is enforced against.

      - `amount: string`

        Amount in minor units of the currency, as an integer decimal string with no leading zeros: "2500" is $25.00 and "50" is fifty cents. A string rather than a number so no float rounding is ever applied.

        maxLength: 19, pattern: ^(0|[1-9]\d*)$

      - `currency: BetaCurrency`

        Uppercase ISO-4217 currency code. `USD` is the only currency currently supported; the accepted set is closed and grows only when a new currency is priced.

    - `output_tokens: optional number`

      Total output tokens generated across all turns.

      format: int64

    - `server_tool_use: optional BetaManagedAgentsServerToolUsage or null`

      Cumulative server-executed tool usage across all turns of this thread. Absent until server-tool tracking is available for the thread.

      - `web_fetch_requests: optional number`

        Number of server-executed web fetch requests.

        format: int32

      - `web_search_requests: optional number`

        Number of server-executed web search requests.

        format: int32

- `next_page: optional string`

  Opaque cursor for the next page. Omitted when there are no more results.

  pattern: ^page_[A-Za-z0-9_-]+$

## Example

```bash
curl https://bedrock.$AWS_REGION.amazonaws.com/anthropic/v1/sessions/$SESSION_ID/threads \
    -H 'anthropic-version: 2026-10-21' \
    -H 'anthropic-beta: managed-agents-2026-04-01' \
    --aws-sigv4 "aws:amz:$AWS_REGION:bedrock" \
    --user "$AWS_ACCESS_KEY_ID:$AWS_SECRET_ACCESS_KEY" \
    -H "x-amz-security-token: $AWS_SESSION_TOKEN"
```

### Response (200)

```json
{
  "data": [
    {
      "id": "sthr_011CZkZVWa6oJjw1rgXZpnBt",
      "agent": {
        "id": "agent_011CZkYqphY8vELVzwCUpqiQ",
        "description": "A focused research subagent.",
        "mcp_servers": [],
        "model": {
          "id": "us.anthropic.claude-sonnet-5-5",
          "effort": {
            "type": "low"
          },
          "inference_geo": "inference_geo",
          "speed": "standard"
        },
        "name": "Researcher",
        "skills": [],
        "system": "You are a research subagent that gathers and summarises sources for the coordinating agent.",
        "tools": [
          {
            "configs": [],
            "default_config": {
              "enabled": true,
              "permission_policy": {
                "type": "always_ask"
              }
            },
            "type": "agent_toolset_20260401"
          }
        ],
        "type": "agent",
        "version": 1
      },
      "archived_at": null,
      "created_at": "2026-03-15T10:00:00Z",
      "parent_thread_id": null,
      "session_id": "sesn_011CZkZAtmR3yMPDzynEDxu7",
      "stats": {
        "active_seconds": 0,
        "duration_seconds": 0,
        "startup_seconds": 0
      },
      "status": "idle",
      "type": "session_thread",
      "updated_at": "2026-03-15T10:00:00Z",
      "usage": {
        "active_seconds": 0,
        "cache_creation": {
          "ephemeral_1h_input_tokens": 0,
          "ephemeral_5m_input_tokens": 0
        },
        "cache_read_input_tokens": 0,
        "input_tokens": 0,
        "list_cost": {
          "amount": "2500",
          "currency": "USD"
        },
        "output_tokens": 0,
        "server_tool_use": {
          "web_fetch_requests": 0,
          "web_search_requests": 3
        }
      }
    }
  ],
  "next_page": "page_N"
}
```