---
title: List Session Threads
url: https://platform.claude.com/docs/en/api/beta/sessions/threads/list
---

# List Session Threads

See the [Amazon Bedrock version](/docs/en/api/http/beta/bedrock/sessions/threads/list.md) of this page.

**GET** `/v1/sessions/{session_id}/threads`

List Session Threads

## Path parameters

- `session_id: string`

## Query parameters

- `limit: optional number`

  Maximum results per page. Defaults to 1000.

  format: int32, maximum: 1000

- `page: optional string`

  Opaque pagination cursor from a previous response's `next_page`. Forward-only.

- `"statuses[]": optional array of BetaManagedAgentsSessionThreadStatus`

  Return only threads that have one of these statuses.

  Repeat the parameter to give more than one status. Leave it out to return threads of every status.

  - `"running"`

  - `"idle"`

  - `"rescheduling"`

  - `"terminated"`

## Headers

- `"anthropic-version": optional string`

  The version of the Claude API you want to use.

  Read more about versioning and our version history [here](https://platform.claude.com/docs/en/api/versioning?sdk=http).

- `"anthropic-beta": optional array of AnthropicBeta`

  This endpoint is in beta: requests must send `managed-agents-2026-04-01` in this header.

  - `string`

  - `"computer-use-2024-10-22"`

  - `"computer-use-2025-01-24"`

  - `"output-128k-2025-02-19"`

  - `"mcp-client-2025-04-04"`

  - `"mcp-client-2025-11-20"`

  - `"dev-full-thinking-2025-05-14"`

  - `"interleaved-thinking-2025-05-14"`

  - `"code-execution-2025-05-22"`

  - `"context-1m-2025-08-07"`

  - `"context-management-2025-06-27"`

  - `"model-context-window-exceeded-2025-08-26"`

  - `"fast-mode-2026-02-01"`

  - `"output-300k-2026-03-24"`

  - `"user-profiles-2026-03-24"`

  - `"user-profiles-2026-08-18"`

  - `"user-profiles-2026-09-04"`

  - `"advisor-tool-2026-03-01"`

  - `"managed-agents-2026-04-01"`

  - `"dreaming-2026-04-21"`

  - `"thinking-token-count-2026-05-13"`

  - `"server-side-fallback-2026-06-01"`

  - `"server-side-fallback-2026-07-01"`

  - `"fallback-credit-2026-06-01"`

  - `"fallback-credit-2026-07-01"`

  - `"agent-memory-2026-07-22"`

  - `"mid-conversation-tool-changes-2026-07-01"`

  - `"compact-2026-01-12"`

  - `"computer-use-2025-11-24"`

  - `"mcp-tunnels-2026-06-22"`

  - `"structured-outputs-2025-11-13"`

  - `"task-budgets-2026-03-13"`

  - `"thinking-display-updates-2026-08-18"`

  - `"mid-conversation-output-config-2026-07-01"`

  - `"thinking-binding-controls-2026-08-01"`

  - `"mid-conversation-system-clear-at-2026-08-21"`

  - `"compact-2026-09-04"`

  - `"inline-tools-2026-09-15"`

  - `"mcp-client-2026-09-15"`

  - `"ce-plugins-2026-09-01"`

  - `"spend-limit-reads-2026-09-26"`

  - `"telemetry-destinations-2026-08-11"`

  - `"webhooks-2026-10-07"`

  - `"admin-user-sign-out-2026-10-08"`

  - `"message-threads-2026-08-12"`

  - `"analytics-usage-cost-2026-08-24"`

  - `"experimental-claude-tag-2026-10-21"`

  - `"admin-ip-allowlist-2026-10-22"`

  - `"ce-claude-code-managed-settings-2026-10-06"`

  - `"ce-connectors-2026-09-16"`

  - `"ce-project-tags-2026-10-09"`

  - `"efs-2026-10-01"`

  - `"google-managed-data-controls-2026-09-01"`

  - `"mcp-client-2026-11-21"`

  - `"platform-efs-attestation-2026-11-05"`

  - `"resumption-2026-10-08"`

  - `"thinking-display-titles-2026-12-01"`

  - `"user-profiles-billing-2026-10-01"`

- `"anthropic-workspace-id": optional string`

  Optional header to select the Workspace for this request. The value is a Workspace ID (for example, `wrkspc_011CZkZaBF1tNoB5wlCeusgy`).

  Only needed for credentials that can act on more than one Workspace. A credential that belongs to a specific Workspace may omit it; if sent, it must match that Workspace.

## Returns

- `data: optional array of BetaManagedAgentsSessionThread`

  Threads in the session, primary first then children in spawn order.

  - `type: "session_thread"`

  - `id: string`

    Unique identifier for this thread.

  - `agent: BetaManagedAgentsSessionThreadAgent or BetaManagedAgentsAdvisor or BetaManagedAgentsInlineAgent`

    Resolved agent definition for this thread. Snapshot of the agent at thread creation time.

    - `BetaManagedAgentsSessionThreadAgent object`

      Resolved `agent` definition for a single `session_thread`. Snapshot of the agent at thread creation time. The multiagent roster is not repeated here; read it from `Session.agent`.

      - `type: "agent"`

      - `id: string`

      - `description: string or null`

      - `execution_identity: BetaManagedAgentsExecutionIdentity`

        Execution principal snapshotted from the agent at session creation. Always present; `{"type": "service_account"}` when runs carry no customer-named principal.

        - `BetaManagedAgentsAWSRoleExecutionIdentity object`

          An AWS IAM role principal as returned in API responses.

          - `type: "aws_role"`

          - `role_arn: string`

            The IAM role's ARN.

        - `BetaManagedAgentsServiceAccountExecutionIdentity object`

          The Anthropic-managed service account as returned in API responses.

          - `type: "service_account"`

      - `mcp_servers: array of BetaManagedAgentsMCPServerURLDefinition`

        - `type: "url"`

        - `name: string`

        - `url: string`

      - `model: BetaManagedAgentsModelConfig`

        Model identifier and configuration.

        - `id: BetaManagedAgentsModel`

          The model that will power your agent.

          See [models](https://docs.anthropic.com/en/docs/models-overview) for additional details and options.

          - `"claude-opus-5-6"`

            Powerful intelligence for coding, knowledge work, and long-running agents

          - `"claude-sonnet-5-6"`

            Efficient model for coding and agents

          - `"claude-fable-5-2"`

            Built for the most ambitious work in coding, enterprise workflows, and the sciences

          - `"claude-haiku-5-5"`

            Fastest model for high-volume, real-time tasks

          - `"claude-sonnet-5-5"`

            Efficient model for coding and agents

          - `"claude-opus-5-5"`

            Powerful intelligence for coding, knowledge work, and long-running agents

          - `"claude-fable-5-1"`

            Frontier intelligence for ambitious tasks across coding, scientific discovery, and enterprise workflows

          - `"claude-sonnet-5"`

            Efficient model for coding and agents

          - `"claude-fable-5"`

            Next generation of intelligence for the hardest knowledge work and coding problems

          - `"claude-opus-5"`

            Powerful intelligence for long-running agents and coding

          - `"claude-opus-4-8"`

            Powerful intelligence for long-running agents and coding

          - `"claude-opus-4-7"`

            Powerful intelligence for long-running agents and coding

          - `"claude-opus-4-6"`

            Powerful intelligence for long-running agents and coding

          - `"claude-sonnet-4-6"`

            Best combination of speed and intelligence

          - `"claude-haiku-4-5"`

          - `"claude-haiku-4-5-20251001"`

          - `"claude-opus-4-5"`

            **Deprecated**: Will reach end-of-life on January 22, 2027. Please migrate to claude-opus-5-5. Visit https://docs.anthropic.com/en/docs/resources/model-deprecations for more information.

            Powerful intelligence for long-running agents and coding

          - `"claude-opus-4-5-20251101"`

            **Deprecated**: Will reach end-of-life on January 22, 2027. Please migrate to claude-opus-5-5. Visit https://docs.anthropic.com/en/docs/resources/model-deprecations for more information.

            Powerful intelligence for long-running agents and coding

          - `string`

        - `effort: optional BetaManagedAgentsEffortLow or BetaManagedAgentsEffortMedium or BetaManagedAgentsEffortHigh or 2 more`

          How hard Claude works on each inference call. One of `low`, `medium`, `high`, `xhigh`, `max`. Always present; resolved to the per-model default at save time when not supplied.

          - `BetaManagedAgentsEffortLow object`

            Low effort. Favors latency over reasoning depth.

            - `type: "low"`

          - `BetaManagedAgentsEffortMedium object`

            Medium effort. Balances latency and reasoning depth.

            - `type: "medium"`

          - `BetaManagedAgentsEffortHigh object`

            High effort. Favors reasoning depth.

            - `type: "high"`

          - `BetaManagedAgentsEffortXHigh object`

            Extra-high effort. Not all models accept this level.

            - `type: "xhigh"`

          - `BetaManagedAgentsEffortMax object`

            Maximum effort. Favors reasoning depth over latency.

            - `type: "max"`

        - `inference_geo: optional string`

          Geographic region for model inference. When unset, requests fall through to the workspace's default_inference_geo.

        - `speed: optional "standard" or "fast"`

          Inference speed mode. `fast` provides significantly faster output token generation at premium pricing. Defaults to `standard`. Not all models support `fast`; invalid combinations are rejected at create time.

          - `"standard"`

          - `"fast"`

      - `name: string`

      - `skills: array of BetaManagedAgentsAnthropicSkill or BetaManagedAgentsCustomSkill`

        - `BetaManagedAgentsAnthropicSkill object`

          A resolved Anthropic-managed skill.

          - `type: "anthropic"`

          - `skill_id: string`

          - `version: string`

        - `BetaManagedAgentsCustomSkill object`

          A resolved user-created custom skill.

          - `type: "custom"`

          - `skill_id: string`

          - `version: string`

      - `system: string or null`

      - `tools: array of BetaManagedAgentsAgentToolset20260401 or BetaManagedAgentsMCPToolset or BetaManagedAgentsCustomTool`

        - `BetaManagedAgentsAgentToolset20260401 object`

          - `type: "agent_toolset_20260401"`

          - `configs: array of BetaManagedAgentsAgentToolConfig`

            - `BetaManagedAgentsBashToolConfig object`

              Configuration for the bash tool.

              - `type: "bash"`

              - `enabled: boolean`

              - `name: "bash"`

              - `permission_policy: BetaManagedAgentsAlwaysAllowPolicy or BetaManagedAgentsAlwaysAskPolicy or BetaManagedAgentsAutoPolicy`

                Permission policy for tool execution.

                - `BetaManagedAgentsAlwaysAllowPolicy object`

                  Tool calls are automatically approved without user confirmation.

                  - `type: "always_allow"`

                - `BetaManagedAgentsAlwaysAskPolicy object`

                  Tool calls require user confirmation before execution.

                  - `type: "always_ask"`

                - `BetaManagedAgentsAutoPolicy object`

                  The server decides each tool call individually: it judges, from the tool, its input, and the session content so far, whether the call is safe to execute or high-risk, and evaluates it to allow when judged safe and to deny when judged high-risk. A call the server cannot reach a judgement on evaluates to ask, or for some causes to deny, for example when the organization is out of credits or has reached a spend limit.

                  - `type: "auto"`

            - `BetaManagedAgentsEditToolConfig object`

              Configuration for the edit tool.

              - `type: "edit"`

              - `enabled: boolean`

              - `name: "edit"`

              - `permission_policy: BetaManagedAgentsAlwaysAllowPolicy or BetaManagedAgentsAlwaysAskPolicy or BetaManagedAgentsAutoPolicy`

                Permission policy for tool execution.

                - `BetaManagedAgentsAlwaysAllowPolicy object`

                  Tool calls are automatically approved without user confirmation.

                - `BetaManagedAgentsAlwaysAskPolicy object`

                  Tool calls require user confirmation before execution.

                - `BetaManagedAgentsAutoPolicy object`

                  The server decides each tool call individually: it judges, from the tool, its input, and the session content so far, whether the call is safe to execute or high-risk, and evaluates it to allow when judged safe and to deny when judged high-risk. A call the server cannot reach a judgement on evaluates to ask, or for some causes to deny, for example when the organization is out of credits or has reached a spend limit.

            - `BetaManagedAgentsReadToolConfig object`

              Configuration for the read tool.

              - `type: "read"`

              - `enabled: boolean`

              - `name: "read"`

              - `permission_policy: BetaManagedAgentsAlwaysAllowPolicy or BetaManagedAgentsAlwaysAskPolicy or BetaManagedAgentsAutoPolicy`

                Permission policy for tool execution.

                - `BetaManagedAgentsAlwaysAllowPolicy object`

                  Tool calls are automatically approved without user confirmation.

                - `BetaManagedAgentsAlwaysAskPolicy object`

                  Tool calls require user confirmation before execution.

                - `BetaManagedAgentsAutoPolicy object`

                  The server decides each tool call individually: it judges, from the tool, its input, and the session content so far, whether the call is safe to execute or high-risk, and evaluates it to allow when judged safe and to deny when judged high-risk. A call the server cannot reach a judgement on evaluates to ask, or for some causes to deny, for example when the organization is out of credits or has reached a spend limit.

            - `BetaManagedAgentsWriteToolConfig object`

              Configuration for the write tool.

              - `type: "write"`

              - `enabled: boolean`

              - `name: "write"`

              - `permission_policy: BetaManagedAgentsAlwaysAllowPolicy or BetaManagedAgentsAlwaysAskPolicy or BetaManagedAgentsAutoPolicy`

                Permission policy for tool execution.

                - `BetaManagedAgentsAlwaysAllowPolicy object`

                  Tool calls are automatically approved without user confirmation.

                - `BetaManagedAgentsAlwaysAskPolicy object`

                  Tool calls require user confirmation before execution.

                - `BetaManagedAgentsAutoPolicy object`

                  The server decides each tool call individually: it judges, from the tool, its input, and the session content so far, whether the call is safe to execute or high-risk, and evaluates it to allow when judged safe and to deny when judged high-risk. A call the server cannot reach a judgement on evaluates to ask, or for some causes to deny, for example when the organization is out of credits or has reached a spend limit.

            - `BetaManagedAgentsGlobToolConfig object`

              Configuration for the glob tool.

              - `type: "glob"`

              - `enabled: boolean`

              - `name: "glob"`

              - `permission_policy: BetaManagedAgentsAlwaysAllowPolicy or BetaManagedAgentsAlwaysAskPolicy or BetaManagedAgentsAutoPolicy`

                Permission policy for tool execution.

                - `BetaManagedAgentsAlwaysAllowPolicy object`

                  Tool calls are automatically approved without user confirmation.

                - `BetaManagedAgentsAlwaysAskPolicy object`

                  Tool calls require user confirmation before execution.

                - `BetaManagedAgentsAutoPolicy object`

                  The server decides each tool call individually: it judges, from the tool, its input, and the session content so far, whether the call is safe to execute or high-risk, and evaluates it to allow when judged safe and to deny when judged high-risk. A call the server cannot reach a judgement on evaluates to ask, or for some causes to deny, for example when the organization is out of credits or has reached a spend limit.

            - `BetaManagedAgentsGrepToolConfig object`

              Configuration for the grep tool.

              - `type: "grep"`

              - `enabled: boolean`

              - `name: "grep"`

              - `permission_policy: BetaManagedAgentsAlwaysAllowPolicy or BetaManagedAgentsAlwaysAskPolicy or BetaManagedAgentsAutoPolicy`

                Permission policy for tool execution.

                - `BetaManagedAgentsAlwaysAllowPolicy object`

                  Tool calls are automatically approved without user confirmation.

                - `BetaManagedAgentsAlwaysAskPolicy object`

                  Tool calls require user confirmation before execution.

                - `BetaManagedAgentsAutoPolicy object`

                  The server decides each tool call individually: it judges, from the tool, its input, and the session content so far, whether the call is safe to execute or high-risk, and evaluates it to allow when judged safe and to deny when judged high-risk. A call the server cannot reach a judgement on evaluates to ask, or for some causes to deny, for example when the organization is out of credits or has reached a spend limit.

            - `BetaManagedAgentsWebFetchToolConfig object`

              Configuration for the web_fetch tool.

              - `type: "web_fetch"`

              - `enabled: boolean`

              - `name: "web_fetch"`

              - `permission_policy: BetaManagedAgentsAlwaysAllowPolicy or BetaManagedAgentsAlwaysAskPolicy or BetaManagedAgentsAutoPolicy`

                Permission policy for tool execution.

                - `BetaManagedAgentsAlwaysAllowPolicy object`

                  Tool calls are automatically approved without user confirmation.

                - `BetaManagedAgentsAlwaysAskPolicy object`

                  Tool calls require user confirmation before execution.

                - `BetaManagedAgentsAutoPolicy object`

                  The server decides each tool call individually: it judges, from the tool, its input, and the session content so far, whether the call is safe to execute or high-risk, and evaluates it to allow when judged safe and to deny when judged high-risk. A call the server cannot reach a judgement on evaluates to ask, or for some causes to deny, for example when the organization is out of credits or has reached a spend limit.

              - `url_sources: BetaManagedAgentsWebFetchURLSources or null`

                Which sources contribute URLs the tool may fetch, always in the object form. Null when not set, which allows every source.

                - `client_tool_results: BetaManagedAgentsWebFetchURLSourceToolFilter or null`

                  Which custom tools' results contribute URLs that may be fetched. Null when not set, which allows every custom tool's results.

                  - `BetaManagedAgentsWebFetchURLSourceAll object`

                    Every URL from this source may be fetched. This is the default.

                    - `type: "all"`

                  - `BetaManagedAgentsWebFetchURLSourceNone object`

                    This source contributes no URLs that may be fetched.

                    - `type: "none"`

                  - `BetaManagedAgentsWebFetchURLSourceOnly object`

                    Only the named tools' results contribute URLs that may be fetched.

                    - `type: "only"`

                    - `tools: array of BetaManagedAgentsWebFetchURLSourceToolReference`

                      The tools whose results contribute. Between 1 and 128 entries, each with a different name. An empty list is rejected; use "none" to allow no tool's results.

                      - `type: "tool_reference"`

                        Must be "tool_reference".

                      - `name: string`

                        Name of the tool. Compared exactly, so upper and lower case letters are different.

                        minLength: 1, maxLength: 128

                  - `BetaManagedAgentsWebFetchURLSourceExcept object`

                    Every tool's results contribute URLs that may be fetched, except the named tools' results.

                    - `type: "except"`

                    - `tools: array of BetaManagedAgentsWebFetchURLSourceToolReference`

                      The tools whose results do not contribute. Between 1 and 128 entries, each with a different name. An empty list is rejected; use "all" to leave out no tool's results.

                      - `type: "tool_reference"`

                        Must be "tool_reference".

                      - `name: string`

                        Name of the tool. Compared exactly, so upper and lower case letters are different.

                        minLength: 1, maxLength: 128

                - `server_tool_results: BetaManagedAgentsWebFetchURLSourceToolFilter or null`

                  Which of the web_search and web_fetch tools' results contribute URLs that may be fetched. Null when not set, which allows both.

                - `user_input: BetaManagedAgentsWebFetchURLSourceUserInput or null`

                  Whether URLs in the text of user messages may be fetched. Null when not set, which allows them.

                  - `BetaManagedAgentsWebFetchURLSourceAll object`

                    Every URL from this source may be fetched. This is the default.

                  - `BetaManagedAgentsWebFetchURLSourceNone object`

                    This source contributes no URLs that may be fetched.

              - `allowed_domains: optional array of string`

              - `blocked_domains: optional array of string`

              - `max_content_tokens: optional number or null`

                format: int32

            - `BetaManagedAgentsWebSearchToolConfig object`

              Configuration for the web_search tool.

              - `type: "web_search"`

              - `enabled: boolean`

              - `name: "web_search"`

              - `permission_policy: BetaManagedAgentsAlwaysAllowPolicy or BetaManagedAgentsAlwaysAskPolicy or BetaManagedAgentsAutoPolicy`

                Permission policy for tool execution.

                - `BetaManagedAgentsAlwaysAllowPolicy object`

                  Tool calls are automatically approved without user confirmation.

                - `BetaManagedAgentsAlwaysAskPolicy object`

                  Tool calls require user confirmation before execution.

                - `BetaManagedAgentsAutoPolicy object`

                  The server decides each tool call individually: it judges, from the tool, its input, and the session content so far, whether the call is safe to execute or high-risk, and evaluates it to allow when judged safe and to deny when judged high-risk. A call the server cannot reach a judgement on evaluates to ask, or for some causes to deny, for example when the organization is out of credits or has reached a spend limit.

              - `allowed_domains: optional array of string`

              - `blocked_domains: optional array of string`

              - `user_location: optional BetaManagedAgentsUserLocation or null`

                Approximate user location for search result localization.

                - `type: "approximate"`

                  Location precision. Only "approximate" is supported.

                - `city: optional string or null`

                  City name.

                  minLength: 1, maxLength: 255

                - `country: optional string or null`

                  Two-letter ISO 3166-1 country code, uppercase.

                  pattern: ^[A-Z]{2}$

                - `region: optional string or null`

                  Region or state name.

                  minLength: 1, maxLength: 255

                - `timezone: optional string or null`

                  IANA timezone identifier, e.g. "America/Los_Angeles".

                  minLength: 1, maxLength: 255

          - `default_config: BetaManagedAgentsAgentToolsetDefaultConfig`

            Resolved default configuration for agent tools.

            - `enabled: boolean`

            - `permission_policy: BetaManagedAgentsAlwaysAllowPolicy or BetaManagedAgentsAlwaysAskPolicy or BetaManagedAgentsAutoPolicy`

              Permission policy for tool execution.

              - `BetaManagedAgentsAlwaysAllowPolicy object`

                Tool calls are automatically approved without user confirmation.

              - `BetaManagedAgentsAlwaysAskPolicy object`

                Tool calls require user confirmation before execution.

              - `BetaManagedAgentsAutoPolicy object`

                The server decides each tool call individually: it judges, from the tool, its input, and the session content so far, whether the call is safe to execute or high-risk, and evaluates it to allow when judged safe and to deny when judged high-risk. A call the server cannot reach a judgement on evaluates to ask, or for some causes to deny, for example when the organization is out of credits or has reached a spend limit.

        - `BetaManagedAgentsMCPToolset object`

          - `type: "mcp_toolset"`

          - `configs: array of BetaManagedAgentsMCPToolConfig`

            - `enabled: boolean`

            - `name: string`

            - `permission_policy: BetaManagedAgentsAlwaysAllowPolicy or BetaManagedAgentsAlwaysAskPolicy or BetaManagedAgentsAutoPolicy`

              Permission policy for tool execution.

              - `BetaManagedAgentsAlwaysAllowPolicy object`

                Tool calls are automatically approved without user confirmation.

              - `BetaManagedAgentsAlwaysAskPolicy object`

                Tool calls require user confirmation before execution.

              - `BetaManagedAgentsAutoPolicy object`

                The server decides each tool call individually: it judges, from the tool, its input, and the session content so far, whether the call is safe to execute or high-risk, and evaluates it to allow when judged safe and to deny when judged high-risk. A call the server cannot reach a judgement on evaluates to ask, or for some causes to deny, for example when the organization is out of credits or has reached a spend limit.

          - `default_config: BetaManagedAgentsMCPToolsetDefaultConfig`

            Resolved default configuration for all tools from an MCP server.

            - `enabled: boolean`

            - `permission_policy: BetaManagedAgentsAlwaysAllowPolicy or BetaManagedAgentsAlwaysAskPolicy or BetaManagedAgentsAutoPolicy`

              Permission policy for tool execution.

              - `BetaManagedAgentsAlwaysAllowPolicy object`

                Tool calls are automatically approved without user confirmation.

              - `BetaManagedAgentsAlwaysAskPolicy object`

                Tool calls require user confirmation before execution.

              - `BetaManagedAgentsAutoPolicy object`

                The server decides each tool call individually: it judges, from the tool, its input, and the session content so far, whether the call is safe to execute or high-risk, and evaluates it to allow when judged safe and to deny when judged high-risk. A call the server cannot reach a judgement on evaluates to ask, or for some causes to deny, for example when the organization is out of credits or has reached a spend limit.

          - `mcp_server_name: string`

        - `BetaManagedAgentsCustomTool object`

          A custom tool as returned in API responses.

          - `type: "custom"`

          - `description: string`

          - `input_schema: BetaManagedAgentsCustomToolInputSchema`

            JSON Schema for custom tool input parameters.

            - `type: "object"`

            - `properties: optional map[unknown] or null`

            - `required: optional array of string or null`

          - `name: string`

          - `permission_policy: optional BetaManagedAgentsAlwaysAllowPolicy or BetaManagedAgentsAlwaysAskPolicy or BetaManagedAgentsAutoPolicy`

            Permission policy for this tool. Can be absent when none was set, which means always_allow.

            - `BetaManagedAgentsAlwaysAllowPolicy object`

              Tool calls are automatically approved without user confirmation.

            - `BetaManagedAgentsAlwaysAskPolicy object`

              Tool calls require user confirmation before execution.

            - `BetaManagedAgentsAutoPolicy object`

              The server decides each tool call individually: it judges, from the tool, its input, and the session content so far, whether the call is safe to execute or high-risk, and evaluates it to allow when judged safe and to deny when judged high-risk. A call the server cannot reach a judgement on evaluates to ask, or for some causes to deny, for example when the organization is out of credits or has reached a spend limit.

      - `version: number`

        format: int32

    - `BetaManagedAgentsAdvisor object`

      Platform advisor roster entry: a model the session's primary thread may consult mid-turn.

      - `type: "advisor"`

      - `model: string`

        The advisor model id.

    - `BetaManagedAgentsInlineAgent object`

      An agent that has no Agent resource, and so no `id` or `version`. It is defined inline, in a workflow run's plan or when a session thread is spawned, and is not saved.

      - `type: "inline"`

      - `description: string or null`

      - `execution_identity: BetaManagedAgentsExecutionIdentity`

        The session's execution principal.

      - `mcp_servers: array of BetaManagedAgentsMCPServerURLDefinition`

        - `type: "url"`

        - `name: string`

        - `url: string`

      - `model: BetaManagedAgentsModelConfig`

        Model identifier and configuration.

      - `name: string`

        The name that the agent's definition gave, or one that the server assigned.

      - `skills: array of BetaManagedAgentsAnthropicSkill or BetaManagedAgentsCustomSkill`

        - `BetaManagedAgentsAnthropicSkill object`

          A resolved Anthropic-managed skill.

        - `BetaManagedAgentsCustomSkill object`

          A resolved user-created custom skill.

      - `system: string or null`

      - `tools: array of BetaManagedAgentsAgentToolset20260401 or BetaManagedAgentsMCPToolset or BetaManagedAgentsCustomTool`

        - `BetaManagedAgentsAgentToolset20260401 object`

        - `BetaManagedAgentsMCPToolset object`

        - `BetaManagedAgentsCustomTool object`

          A custom tool as returned in API responses.

  - `archived_at: string or null`

    When the thread was archived. Null if not archived.

    format: date-time

  - `created_at: string`

    When the thread was created.

    format: date-time

  - `parent_thread_id: string or null`

    Parent thread that spawned this thread. Null for the primary thread.

  - `session_id: string`

    The session this thread belongs to.

  - `stats: BetaManagedAgentsSessionThreadStats or null`

    Timing statistics for this thread. Null until the thread's first status transition.

    - `active_seconds: optional number`

      Cumulative time in seconds the thread spent actively running. Excludes idle time.

      format: double

    - `duration_seconds: optional number`

      Elapsed time since thread creation in seconds. For archived threads, frozen at the final update.

      format: double

    - `startup_seconds: optional number`

      Time in seconds for the thread to begin running. Zero for child threads, which start immediately.

      format: double

  - `status: BetaManagedAgentsSessionThreadStatus`

    Current execution status of the thread.

    - `"running"`

    - `"idle"`

    - `"rescheduling"`

    - `"terminated"`

  - `updated_at: string`

    When the thread was last updated.

    format: date-time

  - `usage: BetaManagedAgentsSessionThreadUsage or null`

    Cumulative token usage for this thread. Null until the thread's first idle transition.

    - `active_seconds: optional number`

      Cumulative time in seconds this thread spent in running status. Equal to `stats.active_seconds`; surfaced here so a thread's usage carries every quantity its cost is priced on.

      format: double

    - `cache_creation: optional BetaManagedAgentsCacheCreationUsage`

      Tokens used to create prompt cache entries, broken down by cache TTL.

      - `ephemeral_1h_input_tokens: optional number`

        Tokens used to create 1-hour ephemeral cache entries.

        format: int64

      - `ephemeral_5m_input_tokens: optional number`

        Tokens used to create 5-minute ephemeral cache entries.

        format: int64

    - `cache_read_input_tokens: optional number`

      Total tokens read from prompt cache.

      format: int64

    - `input_tokens: optional number`

      Total input tokens consumed across all turns.

      format: int64

    - `list_cost: optional BetaMonetaryAmount or null`

      Cumulative list cost of this thread across all turns, priced at public list rates. Absent until cost tracking is available for the thread. Each figure is rounded to the nearest cent independently and the session's aggregate `usage.list_cost` additionally includes session runtime, so per-thread costs do not sum exactly to the session figure; the session figure is authoritative and is what a budget is enforced against.

      - `amount: string`

        Amount in minor units of the currency, as an integer decimal string with no leading zeros: "2500" is $25.00 and "50" is fifty cents. A string rather than a number so no float rounding is ever applied.

        maxLength: 19, pattern: ^(0|[1-9]\d*)$

      - `currency: BetaCurrency`

        Uppercase ISO-4217 currency code. `USD` is the only currency currently supported; the accepted set is closed and grows only when a new currency is priced.

    - `output_tokens: optional number`

      Total output tokens generated across all turns.

      format: int64

    - `server_tool_use: optional BetaManagedAgentsServerToolUsage or null`

      Cumulative server-executed tool usage across all turns of this thread. Absent until server-tool tracking is available for the thread.

      - `web_fetch_requests: optional number`

        Number of server-executed web fetch requests.

        format: int32

      - `web_search_requests: optional number`

        Number of server-executed web search requests.

        format: int32

  - `workflow_run_id: string or null`

    Identifier of the workflow run that created the thread, or `null` for any other thread.

- `next_page: optional string or null`

  Opaque cursor for the next page. Null when no more results.

## Example

```bash
curl https://api.anthropic.com/v1/sessions/$SESSION_ID/threads \
    -H 'anthropic-version: 2026-10-21' \
    -H 'anthropic-beta: managed-agents-2026-04-01' \
    -H "Authorization: Bearer $ANTHROPIC_API_KEY"
```

### Response (200)

```json
{
  "data": [
    {
      "id": "sthr_011CZkZVWa6oJjw1rgXZpnBt",
      "agent": {
        "id": "agent_011CZkYqphY8vELVzwCUpqiQ",
        "description": "A focused research subagent.",
        "execution_identity": {
          "type": "service_account"
        },
        "mcp_servers": [],
        "model": {
          "id": "claude-opus-5-5",
          "effort": {
            "type": "low"
          },
          "inference_geo": "inference_geo",
          "speed": "standard"
        },
        "name": "Researcher",
        "skills": [],
        "system": "You are a research subagent that gathers and summarises sources for the coordinating agent.",
        "tools": [
          {
            "configs": [],
            "default_config": {
              "enabled": true,
              "permission_policy": {
                "type": "always_ask"
              }
            },
            "type": "agent_toolset_20260401"
          }
        ],
        "type": "agent",
        "version": 1
      },
      "archived_at": null,
      "created_at": "2026-03-15T10:00:00Z",
      "parent_thread_id": null,
      "session_id": "sesn_011CZkZAtmR3yMPDzynEDxu7",
      "stats": {
        "active_seconds": 0,
        "duration_seconds": 0,
        "startup_seconds": 0
      },
      "status": "idle",
      "type": "session_thread",
      "updated_at": "2026-03-15T10:00:00Z",
      "usage": {
        "active_seconds": 0,
        "cache_creation": {
          "ephemeral_1h_input_tokens": 0,
          "ephemeral_5m_input_tokens": 0
        },
        "cache_read_input_tokens": 0,
        "input_tokens": 0,
        "list_cost": {
          "amount": "2500",
          "currency": "USD"
        },
        "output_tokens": 0,
        "server_tool_use": {
          "web_fetch_requests": 0,
          "web_search_requests": 3
        }
      },
      "workflow_run_id": null
    }
  ],
  "next_page": "page_MjAyNS0wNS0xNFQwMDowMDowMFo="
}
```

## Example (Claude Platform on AWS)

```bash
curl https://aws-external-anthropic.$AWS_REGION.api.aws/v1/sessions/$SESSION_ID/threads \
    -H 'anthropic-version: 2026-10-21' \
    -H 'anthropic-beta: managed-agents-2026-04-01' \
    --aws-sigv4 "aws:amz:$AWS_REGION:aws-external-anthropic" \
    --user "$AWS_ACCESS_KEY_ID:$AWS_SECRET_ACCESS_KEY" \
    -H "x-amz-security-token: $AWS_SESSION_TOKEN" \
    -H "anthropic-workspace-id: $ANTHROPIC_AWS_WORKSPACE_ID"
```

## Example (Google Cloud, Anthropic managed)

```bash
curl https://claude.googleapis.com/v1/projects/$ANTHROPIC_GOOGLE_CLOUD_PROJECT/locations/global/workspaces/$ANTHROPIC_GOOGLE_CLOUD_WORKSPACE_ID/invoke/v1/sessions/$SESSION_ID/threads \
    -H 'anthropic-version: 2026-10-21' \
    -H 'anthropic-beta: managed-agents-2026-04-01' \
    -H "Authorization: Bearer $(gcloud auth application-default print-access-token)"
```