---
title: List Sessions (Amazon Bedrock)
url: https://platform.claude.com/docs/en/api/beta/bedrock/sessions/list
---

# List Sessions (Amazon Bedrock)

**GET** `/anthropic/v1/sessions`

List Sessions

## Query parameters

- `agent_id: optional string`

  Filter sessions created with this agent ID.

- `agent_version: optional number`

  Filter by agent version. Only applies when `agent_id` is also set.

  format: int32

- `"created_at[gt]": optional string`

  Return sessions created after this time (exclusive).

  format: date-time

- `"created_at[gte]": optional string`

  Return sessions created at or after this time (inclusive).

  format: date-time

- `"created_at[lt]": optional string`

  Return sessions created before this time (exclusive).

  format: date-time

- `"created_at[lte]": optional string`

  Return sessions created at or before this time (inclusive).

  format: date-time

- `created_by_me: optional boolean`

  When true, returns only sessions that the caller created. Default: false.

- `include_archived: optional boolean`

  When true, includes archived sessions. Default: false (exclude archived).

- `limit: optional number`

  Maximum results per page. Default 100, maximum 100.

  format: int32, maximum: 100

- `memory_store_id: optional string`

  Filter sessions whose resources contain a `memory_store` with this memory store ID.

- `order: optional "asc" or "desc"`

  Sort direction for results, ordered by `created_at`. Defaults to `desc` (newest first).

  - `"asc"`

  - `"desc"`

- `page: optional string`

  Opaque pagination cursor from a previous response.

- `"statuses[]": optional array of "rescheduling" or "running" or "idle" or "terminated"`

  Filter by session status. Repeat the parameter to match any of multiple statuses.

  - `"rescheduling"`

    Transient error occurred, retrying automatically.

  - `"running"`

    Agent is actively executing.

  - `"idle"`

    Agent is waiting for input, including user messages or tool confirmations. Sessions start in idle.

  - `"terminated"`

    Session has ended, either due to an error or completion.

## Headers

- `"anthropic-version": optional string`

  The version of the Claude API you want to use.

  Read more about versioning and our version history [here](https://platform.claude.com/docs/en/api/versioning?sdk=http).

- `"anthropic-beta": optional array of AnthropicBeta`

  This endpoint is in beta: requests must send `managed-agents-2026-04-01` in this header.

  - `string`

  - `"computer-use-2024-10-22"`

  - `"computer-use-2025-01-24"`

  - `"output-128k-2025-02-19"`

  - `"mcp-client-2025-04-04"`

  - `"mcp-client-2025-11-20"`

  - `"dev-full-thinking-2025-05-14"`

  - `"interleaved-thinking-2025-05-14"`

  - `"code-execution-2025-05-22"`

  - `"context-1m-2025-08-07"`

  - `"context-management-2025-06-27"`

  - `"model-context-window-exceeded-2025-08-26"`

  - `"fast-mode-2026-02-01"`

  - `"output-300k-2026-03-24"`

  - `"user-profiles-2026-03-24"`

  - `"user-profiles-2026-08-18"`

  - `"user-profiles-2026-09-04"`

  - `"advisor-tool-2026-03-01"`

  - `"managed-agents-2026-04-01"`

  - `"dreaming-2026-04-21"`

  - `"thinking-token-count-2026-05-13"`

  - `"server-side-fallback-2026-06-01"`

  - `"server-side-fallback-2026-07-01"`

  - `"fallback-credit-2026-06-01"`

  - `"fallback-credit-2026-07-01"`

  - `"agent-memory-2026-07-22"`

  - `"mid-conversation-tool-changes-2026-07-01"`

  - `"compact-2026-01-12"`

  - `"computer-use-2025-11-24"`

  - `"mcp-tunnels-2026-06-22"`

  - `"structured-outputs-2025-11-13"`

  - `"task-budgets-2026-03-13"`

  - `"thinking-display-updates-2026-08-18"`

  - `"mid-conversation-output-config-2026-07-01"`

  - `"thinking-binding-controls-2026-08-01"`

  - `"mid-conversation-system-clear-at-2026-08-21"`

  - `"compact-2026-09-04"`

  - `"inline-tools-2026-09-15"`

  - `"mcp-client-2026-09-15"`

  - `"ce-plugins-2026-09-01"`

  - `"spend-limit-reads-2026-09-26"`

  - `"telemetry-destinations-2026-08-11"`

  - `"webhooks-2026-10-07"`

  - `"admin-user-sign-out-2026-10-08"`

  - `"message-threads-2026-08-12"`

  - `"analytics-usage-cost-2026-08-24"`

  - `"experimental-claude-tag-2026-10-21"`

  - `"admin-ip-allowlist-2026-10-22"`

  - `"ce-claude-code-managed-settings-2026-10-06"`

  - `"ce-connectors-2026-09-16"`

  - `"ce-project-tags-2026-10-09"`

  - `"efs-2026-10-01"`

  - `"google-managed-data-controls-2026-09-01"`

  - `"mcp-client-2026-11-21"`

  - `"platform-efs-attestation-2026-11-05"`

  - `"resumption-2026-10-08"`

  - `"thinking-display-titles-2026-12-01"`

  - `"user-profiles-billing-2026-10-01"`

## Returns

- `data: array of BetaManagedAgentsBedrockSessionListItem`

  List of sessions.

  - `type: "session"`

  - `id: string`

    Unique identifier of the session.

    maxLength: 64, pattern: ^sesn_(local_)?01[1-9A-HJ-NP-Za-km-z]{22,}$

  - `agent: BetaManagedAgentsBedrockSessionListItemAgent`

    The ID and the version of the agent that the session was created from. Retrieve the session to read its copy of the agent.

    - `id: string`

      Unique identifier of the agent.

    - `version: number`

      Version of the agent the session was created from.

      format: int32

  - `archived_at: string or null`

    When the session was archived. Null if not archived.

    format: date-time

  - `created_at: string`

    When the session was created.

    format: date-time

  - `created_by_me: boolean`

    True when the caller that made this list request created the session. Otherwise false.

  - `resource_arn: string or null`

    ARN of the session itself, not of an IAM role. It never changes. Null for a session that was created without one.

    maxLength: 512

  - `resources: array of BetaManagedAgentsBedrockSessionListItemResource`

    The session's memory store resources, each as its type tag and two IDs. A list shows no other kind of resource: a session whose resources are all of other kinds has an empty list here. Retrieve the session to read every resource in full.

    - `BetaManagedAgentsBedrockSessionListItemMemoryStoreResource object`

      A memory store attached to a `session`, as the list of sessions on Amazon Bedrock returns it: the type tag and the two IDs only. Retrieve the session to read the resource's other fields.

      - `type: "memory_store"`

      - `id: string`

        Unique identifier of the resource.

        pattern: ^sesrsc_(local_)?01[1-9A-HJ-NP-Za-km-z]{22}$

      - `memory_store_id: string`

        ID of the attached memory store (`memstore_...`).

  - `status: "rescheduling" or "running" or "idle" or "terminated"`

    Current status of the session.

    - `"rescheduling"`

      Transient error occurred, retrying automatically.

    - `"running"`

      Agent is actively executing.

    - `"idle"`

      Agent is waiting for input, including user messages or tool confirmations. Sessions start in idle.

    - `"terminated"`

      Session has ended, either due to an error or completion.

  - `title: string or null`

    Human-readable session title. Null until set.

  - `updated_at: string`

    When the session was last updated.

    format: date-time

  - `usage: BetaManagedAgentsBedrockSessionListItemUsage or null`

    Cumulative token usage for the session. A list returns only `input_tokens` and `output_tokens`.

    - `input_tokens: optional number`

      Total input tokens consumed across all turns.

      format: int64

    - `output_tokens: optional number`

      Total output tokens generated across all turns.

      format: int64

- `next_page: optional string or null`

  Opaque cursor for the next page. Null or omitted when there are no more results.

  pattern: ^page_[A-Za-z0-9_-]+$

- `prev_page: optional string or null`

  Opaque cursor for the previous page. Null or omitted on the first page. Pass as the `page` parameter to navigate backward.

  pattern: ^page_[A-Za-z0-9_-]+$

## Example

```bash
curl https://bedrock.$AWS_REGION.amazonaws.com/anthropic/v1/sessions \
    -H 'anthropic-version: 2026-10-21' \
    -H 'anthropic-beta: managed-agents-2026-04-01' \
    --aws-sigv4 "aws:amz:$AWS_REGION:bedrock" \
    --user "$AWS_ACCESS_KEY_ID:$AWS_SECRET_ACCESS_KEY" \
    -H "x-amz-security-token: $AWS_SESSION_TOKEN"
```

### Response (200)

```json
{
  "data": [
    {
      "id": "sesn_011CZkZAtmR3yMPDzynEDxu7",
      "agent": {
        "id": "agent_011CZkYpogX7uDKUyvBTophP",
        "version": 1
      },
      "archived_at": null,
      "created_at": "2026-03-15T10:00:00Z",
      "created_by_me": true,
      "resource_arn": null,
      "resources": [
        {
          "id": "sesrsc_011CZkZB2nPq8yVxKdE4wQ1a",
          "memory_store_id": "memstore_01Wf3kQ8tZxB2mVr7HcJ4aNd",
          "type": "memory_store"
        }
      ],
      "status": "idle",
      "title": "Claim 2291",
      "type": "session",
      "updated_at": "2026-03-15T10:00:00Z",
      "usage": {
        "input_tokens": 0,
        "output_tokens": 0
      }
    }
  ],
  "next_page": "page_N",
  "prev_page": "page_N"
}
```