---
title: List Sessions
url: https://platform.claude.com/docs/en/api/beta/sessions/list
---

# List Sessions

See the [Amazon Bedrock version](/docs/en/api/http/beta/bedrock/sessions/list.md) of this page.

**GET** `/v1/sessions`

List Sessions

## Query parameters

- `agent_id: optional string`

  Filter sessions created with this agent ID.

- `agent_version: optional number`

  Filter by agent version. Only applies when `agent_id` is also set.

  format: int32

- `"created_at[gt]": optional string`

  Return sessions created after this time (exclusive).

  format: date-time

- `"created_at[gte]": optional string`

  Return sessions created at or after this time (inclusive).

  format: date-time

- `"created_at[lt]": optional string`

  Return sessions created before this time (exclusive).

  format: date-time

- `"created_at[lte]": optional string`

  Return sessions created at or before this time (inclusive).

  format: date-time

- `deployment_id: optional string`

  Filter sessions created by this deployment ID.

- `include_archived: optional boolean`

  When true, includes archived sessions. Default: false (exclude archived).

- `limit: optional number`

  Maximum number of results to return.

  format: int32, maximum: 100

- `memory_store_id: optional string`

  Filter sessions whose resources contain a `memory_store` with this memory store ID.

- `order: optional "asc" or "desc"`

  Sort direction for results, ordered by `created_at`. Defaults to `desc` (newest first).

  - `"asc"`

  - `"desc"`

- `page: optional string`

  Opaque pagination cursor from a previous response.

- `"statuses[]": optional array of "rescheduling" or "running" or "idle" or "terminated"`

  Filter by session status. Repeat the parameter to match any of multiple statuses.

  - `"rescheduling"`

    Transient error occurred, retrying automatically.

  - `"running"`

    Agent is actively executing.

  - `"idle"`

    Agent is waiting for input, including user messages or tool confirmations. Sessions start in idle.

  - `"terminated"`

    Session has ended, either due to an error or completion.

## Headers

- `"anthropic-version": optional string`

  The version of the Claude API you want to use.

  Read more about versioning and our version history [here](https://platform.claude.com/docs/en/api/versioning?sdk=http).

- `"anthropic-beta": optional array of AnthropicBeta`

  This endpoint is in beta: requests must send `managed-agents-2026-04-01` in this header.

  - `string`

  - `"computer-use-2024-10-22"`

  - `"computer-use-2025-01-24"`

  - `"output-128k-2025-02-19"`

  - `"mcp-client-2025-04-04"`

  - `"mcp-client-2025-11-20"`

  - `"dev-full-thinking-2025-05-14"`

  - `"interleaved-thinking-2025-05-14"`

  - `"code-execution-2025-05-22"`

  - `"context-1m-2025-08-07"`

  - `"context-management-2025-06-27"`

  - `"model-context-window-exceeded-2025-08-26"`

  - `"fast-mode-2026-02-01"`

  - `"output-300k-2026-03-24"`

  - `"user-profiles-2026-03-24"`

  - `"user-profiles-2026-08-18"`

  - `"user-profiles-2026-09-04"`

  - `"advisor-tool-2026-03-01"`

  - `"managed-agents-2026-04-01"`

  - `"dreaming-2026-04-21"`

  - `"thinking-token-count-2026-05-13"`

  - `"server-side-fallback-2026-06-01"`

  - `"server-side-fallback-2026-07-01"`

  - `"fallback-credit-2026-06-01"`

  - `"fallback-credit-2026-07-01"`

  - `"agent-memory-2026-07-22"`

  - `"mid-conversation-tool-changes-2026-07-01"`

  - `"compact-2026-01-12"`

  - `"computer-use-2025-11-24"`

  - `"mcp-tunnels-2026-06-22"`

  - `"structured-outputs-2025-11-13"`

  - `"task-budgets-2026-03-13"`

  - `"thinking-display-updates-2026-08-18"`

  - `"mid-conversation-output-config-2026-07-01"`

  - `"thinking-binding-controls-2026-08-01"`

  - `"mid-conversation-system-clear-at-2026-08-21"`

  - `"compact-2026-09-04"`

  - `"inline-tools-2026-09-15"`

  - `"mcp-client-2026-09-15"`

  - `"ce-plugins-2026-09-01"`

  - `"spend-limit-reads-2026-09-26"`

  - `"telemetry-destinations-2026-08-11"`

  - `"webhooks-2026-10-07"`

  - `"admin-user-sign-out-2026-10-08"`

  - `"message-threads-2026-08-12"`

  - `"analytics-usage-cost-2026-08-24"`

  - `"experimental-claude-tag-2026-10-21"`

  - `"admin-ip-allowlist-2026-10-22"`

  - `"ce-claude-code-managed-settings-2026-10-06"`

  - `"ce-connectors-2026-09-16"`

  - `"ce-project-tags-2026-10-09"`

  - `"efs-2026-10-01"`

  - `"google-managed-data-controls-2026-09-01"`

  - `"mcp-client-2026-11-21"`

  - `"platform-efs-attestation-2026-11-05"`

  - `"resumption-2026-10-08"`

  - `"thinking-display-titles-2026-12-01"`

  - `"user-profiles-billing-2026-10-01"`

- `"anthropic-workspace-id": optional string`

  Optional header to select the Workspace for this request. The value is a Workspace ID (for example, `wrkspc_011CZkZaBF1tNoB5wlCeusgy`).

  Only needed for credentials that can act on more than one Workspace. A credential that belongs to a specific Workspace may omit it; if sent, it must match that Workspace.

## Returns

- `data: optional array of BetaManagedAgentsSession`

  List of sessions.

  - `type: "session"`

  - `id: string`

  - `agent: BetaManagedAgentsSessionAgent`

    Resolved `agent` definition for a `session`. Snapshot of the `agent` at `session` creation time.

    - `type: "agent"`

    - `id: string`

    - `description: string or null`

    - `execution_identity: BetaManagedAgentsExecutionIdentity`

      Execution principal snapshotted from the agent at session creation. Always present; `{"type": "service_account"}` when runs carry no customer-named principal.

      - `BetaManagedAgentsAWSRoleExecutionIdentity object`

        An AWS IAM role principal as returned in API responses.

        - `type: "aws_role"`

        - `role_arn: string`

          The IAM role's ARN.

      - `BetaManagedAgentsServiceAccountExecutionIdentity object`

        The Anthropic-managed service account as returned in API responses.

        - `type: "service_account"`

    - `mcp_servers: array of BetaManagedAgentsMCPServerURLDefinition`

      - `type: "url"`

      - `name: string`

      - `url: string`

    - `model: BetaManagedAgentsModelConfig`

      Model identifier and configuration.

      - `id: BetaManagedAgentsModel`

        The model that will power your agent.

        See [models](https://docs.anthropic.com/en/docs/models-overview) for additional details and options.

        - `"claude-opus-5-6"`

          Powerful intelligence for coding, knowledge work, and long-running agents

        - `"claude-sonnet-5-6"`

          Efficient model for coding and agents

        - `"claude-fable-5-2"`

          Built for the most ambitious work in coding, enterprise workflows, and the sciences

        - `"claude-haiku-5-5"`

          Fastest model for high-volume, real-time tasks

        - `"claude-sonnet-5-5"`

          Efficient model for coding and agents

        - `"claude-opus-5-5"`

          Powerful intelligence for coding, knowledge work, and long-running agents

        - `"claude-fable-5-1"`

          Frontier intelligence for ambitious tasks across coding, scientific discovery, and enterprise workflows

        - `"claude-sonnet-5"`

          Efficient model for coding and agents

        - `"claude-fable-5"`

          Next generation of intelligence for the hardest knowledge work and coding problems

        - `"claude-opus-5"`

          Powerful intelligence for long-running agents and coding

        - `"claude-opus-4-8"`

          Powerful intelligence for long-running agents and coding

        - `"claude-opus-4-7"`

          Powerful intelligence for long-running agents and coding

        - `"claude-opus-4-6"`

          Powerful intelligence for long-running agents and coding

        - `"claude-sonnet-4-6"`

          Best combination of speed and intelligence

        - `"claude-haiku-4-5"`

        - `"claude-haiku-4-5-20251001"`

        - `"claude-opus-4-5"`

          **Deprecated**: Will reach end-of-life on January 22, 2027. Please migrate to claude-opus-5-5. Visit https://docs.anthropic.com/en/docs/resources/model-deprecations for more information.

          Powerful intelligence for long-running agents and coding

        - `"claude-opus-4-5-20251101"`

          **Deprecated**: Will reach end-of-life on January 22, 2027. Please migrate to claude-opus-5-5. Visit https://docs.anthropic.com/en/docs/resources/model-deprecations for more information.

          Powerful intelligence for long-running agents and coding

        - `string`

      - `effort: optional BetaManagedAgentsEffortLow or BetaManagedAgentsEffortMedium or BetaManagedAgentsEffortHigh or 2 more`

        How hard Claude works on each inference call. One of `low`, `medium`, `high`, `xhigh`, `max`. Always present; resolved to the per-model default at save time when not supplied.

        - `BetaManagedAgentsEffortLow object`

          Low effort. Favors latency over reasoning depth.

          - `type: "low"`

        - `BetaManagedAgentsEffortMedium object`

          Medium effort. Balances latency and reasoning depth.

          - `type: "medium"`

        - `BetaManagedAgentsEffortHigh object`

          High effort. Favors reasoning depth.

          - `type: "high"`

        - `BetaManagedAgentsEffortXHigh object`

          Extra-high effort. Not all models accept this level.

          - `type: "xhigh"`

        - `BetaManagedAgentsEffortMax object`

          Maximum effort. Favors reasoning depth over latency.

          - `type: "max"`

      - `inference_geo: optional string`

        Geographic region for model inference. When unset, requests fall through to the workspace's default_inference_geo.

      - `speed: optional "standard" or "fast"`

        Inference speed mode. `fast` provides significantly faster output token generation at premium pricing. Defaults to `standard`. Not all models support `fast`; invalid combinations are rejected at create time.

        - `"standard"`

        - `"fast"`

    - `multiagent: BetaManagedAgentsSessionMultiagent or null`

      Resolved multiagent orchestration configuration. Null when the agent is single-threaded.

      - `BetaManagedAgentsSessionMultiagentCoordinator object`

        Resolved coordinator topology with full agent definitions for each roster member.

        - `type: "coordinator"`

        - `agents: array of BetaManagedAgentsSessionThreadAgent or BetaManagedAgentsAdvisor`

          Full `agent` definitions the coordinator may spawn as session threads.

          - `BetaManagedAgentsSessionThreadAgent object`

            Resolved `agent` definition for a single `session_thread`. Snapshot of the agent at thread creation time. The multiagent roster is not repeated here; read it from `Session.agent`.

            - `type: "agent"`

            - `id: string`

            - `description: string or null`

            - `execution_identity: BetaManagedAgentsExecutionIdentity`

              Execution principal snapshotted from the agent at session creation. Always present; `{"type": "service_account"}` when runs carry no customer-named principal.

            - `mcp_servers: array of BetaManagedAgentsMCPServerURLDefinition`

              - `type: "url"`

              - `name: string`

              - `url: string`

            - `model: BetaManagedAgentsModelConfig`

              Model identifier and configuration.

            - `name: string`

            - `skills: array of BetaManagedAgentsAnthropicSkill or BetaManagedAgentsCustomSkill`

              - `BetaManagedAgentsAnthropicSkill object`

                A resolved Anthropic-managed skill.

                - `type: "anthropic"`

                - `skill_id: string`

                - `version: string`

              - `BetaManagedAgentsCustomSkill object`

                A resolved user-created custom skill.

                - `type: "custom"`

                - `skill_id: string`

                - `version: string`

            - `system: string or null`

            - `tools: array of BetaManagedAgentsAgentToolset20260401 or BetaManagedAgentsMCPToolset or BetaManagedAgentsCustomTool`

              - `BetaManagedAgentsAgentToolset20260401 object`

                - `type: "agent_toolset_20260401"`

                - `configs: array of BetaManagedAgentsAgentToolConfig`

                  - `BetaManagedAgentsBashToolConfig object`

                    Configuration for the bash tool.

                    - `type: "bash"`

                    - `enabled: boolean`

                    - `name: "bash"`

                    - `permission_policy: BetaManagedAgentsAlwaysAllowPolicy or BetaManagedAgentsAlwaysAskPolicy or BetaManagedAgentsAutoPolicy`

                      Permission policy for tool execution.

                      - `BetaManagedAgentsAlwaysAllowPolicy object`

                        Tool calls are automatically approved without user confirmation.

                        - `type: "always_allow"`

                      - `BetaManagedAgentsAlwaysAskPolicy object`

                        Tool calls require user confirmation before execution.

                        - `type: "always_ask"`

                      - `BetaManagedAgentsAutoPolicy object`

                        The server decides each tool call individually: it judges, from the tool, its input, and the session content so far, whether the call is safe to execute or high-risk, and evaluates it to allow when judged safe and to deny when judged high-risk. A call the server cannot reach a judgement on evaluates to ask, or for some causes to deny, for example when the organization is out of credits or has reached a spend limit.

                        - `type: "auto"`

                  - `BetaManagedAgentsEditToolConfig object`

                    Configuration for the edit tool.

                    - `type: "edit"`

                    - `enabled: boolean`

                    - `name: "edit"`

                    - `permission_policy: BetaManagedAgentsAlwaysAllowPolicy or BetaManagedAgentsAlwaysAskPolicy or BetaManagedAgentsAutoPolicy`

                      Permission policy for tool execution.

                      - `BetaManagedAgentsAlwaysAllowPolicy object`

                        Tool calls are automatically approved without user confirmation.

                      - `BetaManagedAgentsAlwaysAskPolicy object`

                        Tool calls require user confirmation before execution.

                      - `BetaManagedAgentsAutoPolicy object`

                        The server decides each tool call individually: it judges, from the tool, its input, and the session content so far, whether the call is safe to execute or high-risk, and evaluates it to allow when judged safe and to deny when judged high-risk. A call the server cannot reach a judgement on evaluates to ask, or for some causes to deny, for example when the organization is out of credits or has reached a spend limit.

                  - `BetaManagedAgentsReadToolConfig object`

                    Configuration for the read tool.

                    - `type: "read"`

                    - `enabled: boolean`

                    - `name: "read"`

                    - `permission_policy: BetaManagedAgentsAlwaysAllowPolicy or BetaManagedAgentsAlwaysAskPolicy or BetaManagedAgentsAutoPolicy`

                      Permission policy for tool execution.

                      - `BetaManagedAgentsAlwaysAllowPolicy object`

                        Tool calls are automatically approved without user confirmation.

                      - `BetaManagedAgentsAlwaysAskPolicy object`

                        Tool calls require user confirmation before execution.

                      - `BetaManagedAgentsAutoPolicy object`

                        The server decides each tool call individually: it judges, from the tool, its input, and the session content so far, whether the call is safe to execute or high-risk, and evaluates it to allow when judged safe and to deny when judged high-risk. A call the server cannot reach a judgement on evaluates to ask, or for some causes to deny, for example when the organization is out of credits or has reached a spend limit.

                  - `BetaManagedAgentsWriteToolConfig object`

                    Configuration for the write tool.

                    - `type: "write"`

                    - `enabled: boolean`

                    - `name: "write"`

                    - `permission_policy: BetaManagedAgentsAlwaysAllowPolicy or BetaManagedAgentsAlwaysAskPolicy or BetaManagedAgentsAutoPolicy`

                      Permission policy for tool execution.

                      - `BetaManagedAgentsAlwaysAllowPolicy object`

                        Tool calls are automatically approved without user confirmation.

                      - `BetaManagedAgentsAlwaysAskPolicy object`

                        Tool calls require user confirmation before execution.

                      - `BetaManagedAgentsAutoPolicy object`

                        The server decides each tool call individually: it judges, from the tool, its input, and the session content so far, whether the call is safe to execute or high-risk, and evaluates it to allow when judged safe and to deny when judged high-risk. A call the server cannot reach a judgement on evaluates to ask, or for some causes to deny, for example when the organization is out of credits or has reached a spend limit.

                  - `BetaManagedAgentsGlobToolConfig object`

                    Configuration for the glob tool.

                    - `type: "glob"`

                    - `enabled: boolean`

                    - `name: "glob"`

                    - `permission_policy: BetaManagedAgentsAlwaysAllowPolicy or BetaManagedAgentsAlwaysAskPolicy or BetaManagedAgentsAutoPolicy`

                      Permission policy for tool execution.

                      - `BetaManagedAgentsAlwaysAllowPolicy object`

                        Tool calls are automatically approved without user confirmation.

                      - `BetaManagedAgentsAlwaysAskPolicy object`

                        Tool calls require user confirmation before execution.

                      - `BetaManagedAgentsAutoPolicy object`

                        The server decides each tool call individually: it judges, from the tool, its input, and the session content so far, whether the call is safe to execute or high-risk, and evaluates it to allow when judged safe and to deny when judged high-risk. A call the server cannot reach a judgement on evaluates to ask, or for some causes to deny, for example when the organization is out of credits or has reached a spend limit.

                  - `BetaManagedAgentsGrepToolConfig object`

                    Configuration for the grep tool.

                    - `type: "grep"`

                    - `enabled: boolean`

                    - `name: "grep"`

                    - `permission_policy: BetaManagedAgentsAlwaysAllowPolicy or BetaManagedAgentsAlwaysAskPolicy or BetaManagedAgentsAutoPolicy`

                      Permission policy for tool execution.

                      - `BetaManagedAgentsAlwaysAllowPolicy object`

                        Tool calls are automatically approved without user confirmation.

                      - `BetaManagedAgentsAlwaysAskPolicy object`

                        Tool calls require user confirmation before execution.

                      - `BetaManagedAgentsAutoPolicy object`

                        The server decides each tool call individually: it judges, from the tool, its input, and the session content so far, whether the call is safe to execute or high-risk, and evaluates it to allow when judged safe and to deny when judged high-risk. A call the server cannot reach a judgement on evaluates to ask, or for some causes to deny, for example when the organization is out of credits or has reached a spend limit.

                  - `BetaManagedAgentsWebFetchToolConfig object`

                    Configuration for the web_fetch tool.

                    - `type: "web_fetch"`

                    - `enabled: boolean`

                    - `name: "web_fetch"`

                    - `permission_policy: BetaManagedAgentsAlwaysAllowPolicy or BetaManagedAgentsAlwaysAskPolicy or BetaManagedAgentsAutoPolicy`

                      Permission policy for tool execution.

                      - `BetaManagedAgentsAlwaysAllowPolicy object`

                        Tool calls are automatically approved without user confirmation.

                      - `BetaManagedAgentsAlwaysAskPolicy object`

                        Tool calls require user confirmation before execution.

                      - `BetaManagedAgentsAutoPolicy object`

                        The server decides each tool call individually: it judges, from the tool, its input, and the session content so far, whether the call is safe to execute or high-risk, and evaluates it to allow when judged safe and to deny when judged high-risk. A call the server cannot reach a judgement on evaluates to ask, or for some causes to deny, for example when the organization is out of credits or has reached a spend limit.

                    - `url_sources: BetaManagedAgentsWebFetchURLSources or null`

                      Which sources contribute URLs the tool may fetch, always in the object form. Null when not set, which allows every source.

                      - `client_tool_results: BetaManagedAgentsWebFetchURLSourceToolFilter or null`

                        Which custom tools' results contribute URLs that may be fetched. Null when not set, which allows every custom tool's results.

                        - `BetaManagedAgentsWebFetchURLSourceAll object`

                          Every URL from this source may be fetched. This is the default.

                          - `type: "all"`

                        - `BetaManagedAgentsWebFetchURLSourceNone object`

                          This source contributes no URLs that may be fetched.

                          - `type: "none"`

                        - `BetaManagedAgentsWebFetchURLSourceOnly object`

                          Only the named tools' results contribute URLs that may be fetched.

                          - `type: "only"`

                          - `tools: array of BetaManagedAgentsWebFetchURLSourceToolReference`

                            The tools whose results contribute. Between 1 and 128 entries, each with a different name. An empty list is rejected; use "none" to allow no tool's results.

                            - `type: "tool_reference"`

                              Must be "tool_reference".

                            - `name: string`

                              Name of the tool. Compared exactly, so upper and lower case letters are different.

                              minLength: 1, maxLength: 128

                        - `BetaManagedAgentsWebFetchURLSourceExcept object`

                          Every tool's results contribute URLs that may be fetched, except the named tools' results.

                          - `type: "except"`

                          - `tools: array of BetaManagedAgentsWebFetchURLSourceToolReference`

                            The tools whose results do not contribute. Between 1 and 128 entries, each with a different name. An empty list is rejected; use "all" to leave out no tool's results.

                            - `type: "tool_reference"`

                              Must be "tool_reference".

                            - `name: string`

                              Name of the tool. Compared exactly, so upper and lower case letters are different.

                              minLength: 1, maxLength: 128

                      - `server_tool_results: BetaManagedAgentsWebFetchURLSourceToolFilter or null`

                        Which of the web_search and web_fetch tools' results contribute URLs that may be fetched. Null when not set, which allows both.

                      - `user_input: BetaManagedAgentsWebFetchURLSourceUserInput or null`

                        Whether URLs in the text of user messages may be fetched. Null when not set, which allows them.

                        - `BetaManagedAgentsWebFetchURLSourceAll object`

                          Every URL from this source may be fetched. This is the default.

                        - `BetaManagedAgentsWebFetchURLSourceNone object`

                          This source contributes no URLs that may be fetched.

                    - `allowed_domains: optional array of string`

                    - `blocked_domains: optional array of string`

                    - `max_content_tokens: optional number or null`

                      format: int32

                  - `BetaManagedAgentsWebSearchToolConfig object`

                    Configuration for the web_search tool.

                    - `type: "web_search"`

                    - `enabled: boolean`

                    - `name: "web_search"`

                    - `permission_policy: BetaManagedAgentsAlwaysAllowPolicy or BetaManagedAgentsAlwaysAskPolicy or BetaManagedAgentsAutoPolicy`

                      Permission policy for tool execution.

                      - `BetaManagedAgentsAlwaysAllowPolicy object`

                        Tool calls are automatically approved without user confirmation.

                      - `BetaManagedAgentsAlwaysAskPolicy object`

                        Tool calls require user confirmation before execution.

                      - `BetaManagedAgentsAutoPolicy object`

                        The server decides each tool call individually: it judges, from the tool, its input, and the session content so far, whether the call is safe to execute or high-risk, and evaluates it to allow when judged safe and to deny when judged high-risk. A call the server cannot reach a judgement on evaluates to ask, or for some causes to deny, for example when the organization is out of credits or has reached a spend limit.

                    - `allowed_domains: optional array of string`

                    - `blocked_domains: optional array of string`

                    - `user_location: optional BetaManagedAgentsUserLocation or null`

                      Approximate user location for search result localization.

                      - `type: "approximate"`

                        Location precision. Only "approximate" is supported.

                      - `city: optional string or null`

                        City name.

                        minLength: 1, maxLength: 255

                      - `country: optional string or null`

                        Two-letter ISO 3166-1 country code, uppercase.

                        pattern: ^[A-Z]{2}$

                      - `region: optional string or null`

                        Region or state name.

                        minLength: 1, maxLength: 255

                      - `timezone: optional string or null`

                        IANA timezone identifier, e.g. "America/Los_Angeles".

                        minLength: 1, maxLength: 255

                - `default_config: BetaManagedAgentsAgentToolsetDefaultConfig`

                  Resolved default configuration for agent tools.

                  - `enabled: boolean`

                  - `permission_policy: BetaManagedAgentsAlwaysAllowPolicy or BetaManagedAgentsAlwaysAskPolicy or BetaManagedAgentsAutoPolicy`

                    Permission policy for tool execution.

                    - `BetaManagedAgentsAlwaysAllowPolicy object`

                      Tool calls are automatically approved without user confirmation.

                    - `BetaManagedAgentsAlwaysAskPolicy object`

                      Tool calls require user confirmation before execution.

                    - `BetaManagedAgentsAutoPolicy object`

                      The server decides each tool call individually: it judges, from the tool, its input, and the session content so far, whether the call is safe to execute or high-risk, and evaluates it to allow when judged safe and to deny when judged high-risk. A call the server cannot reach a judgement on evaluates to ask, or for some causes to deny, for example when the organization is out of credits or has reached a spend limit.

              - `BetaManagedAgentsMCPToolset object`

                - `type: "mcp_toolset"`

                - `configs: array of BetaManagedAgentsMCPToolConfig`

                  - `enabled: boolean`

                  - `name: string`

                  - `permission_policy: BetaManagedAgentsAlwaysAllowPolicy or BetaManagedAgentsAlwaysAskPolicy or BetaManagedAgentsAutoPolicy`

                    Permission policy for tool execution.

                    - `BetaManagedAgentsAlwaysAllowPolicy object`

                      Tool calls are automatically approved without user confirmation.

                    - `BetaManagedAgentsAlwaysAskPolicy object`

                      Tool calls require user confirmation before execution.

                    - `BetaManagedAgentsAutoPolicy object`

                      The server decides each tool call individually: it judges, from the tool, its input, and the session content so far, whether the call is safe to execute or high-risk, and evaluates it to allow when judged safe and to deny when judged high-risk. A call the server cannot reach a judgement on evaluates to ask, or for some causes to deny, for example when the organization is out of credits or has reached a spend limit.

                - `default_config: BetaManagedAgentsMCPToolsetDefaultConfig`

                  Resolved default configuration for all tools from an MCP server.

                  - `enabled: boolean`

                  - `permission_policy: BetaManagedAgentsAlwaysAllowPolicy or BetaManagedAgentsAlwaysAskPolicy or BetaManagedAgentsAutoPolicy`

                    Permission policy for tool execution.

                    - `BetaManagedAgentsAlwaysAllowPolicy object`

                      Tool calls are automatically approved without user confirmation.

                    - `BetaManagedAgentsAlwaysAskPolicy object`

                      Tool calls require user confirmation before execution.

                    - `BetaManagedAgentsAutoPolicy object`

                      The server decides each tool call individually: it judges, from the tool, its input, and the session content so far, whether the call is safe to execute or high-risk, and evaluates it to allow when judged safe and to deny when judged high-risk. A call the server cannot reach a judgement on evaluates to ask, or for some causes to deny, for example when the organization is out of credits or has reached a spend limit.

                - `mcp_server_name: string`

              - `BetaManagedAgentsCustomTool object`

                A custom tool as returned in API responses.

                - `type: "custom"`

                - `description: string`

                - `input_schema: BetaManagedAgentsCustomToolInputSchema`

                  JSON Schema for custom tool input parameters.

                  - `type: "object"`

                  - `properties: optional map[unknown] or null`

                  - `required: optional array of string or null`

                - `name: string`

                - `permission_policy: optional BetaManagedAgentsAlwaysAllowPolicy or BetaManagedAgentsAlwaysAskPolicy or BetaManagedAgentsAutoPolicy`

                  Permission policy for this tool. Can be absent when none was set, which means always_allow.

                  - `BetaManagedAgentsAlwaysAllowPolicy object`

                    Tool calls are automatically approved without user confirmation.

                  - `BetaManagedAgentsAlwaysAskPolicy object`

                    Tool calls require user confirmation before execution.

                  - `BetaManagedAgentsAutoPolicy object`

                    The server decides each tool call individually: it judges, from the tool, its input, and the session content so far, whether the call is safe to execute or high-risk, and evaluates it to allow when judged safe and to deny when judged high-risk. A call the server cannot reach a judgement on evaluates to ask, or for some causes to deny, for example when the organization is out of credits or has reached a spend limit.

            - `version: number`

              format: int32

          - `BetaManagedAgentsAdvisor object`

            Platform advisor roster entry: a model the session's primary thread may consult mid-turn.

            - `type: "advisor"`

            - `model: string`

              The advisor model id.

      - `BetaManagedAgentsSessionMultiagent20261001 object`

        Resolved multiagent configuration with three members, as copied to the `session` at creation.

        - `type: "multiagent_20261001"`

        - `advisor: BetaManagedAgentsMultiagentAdvisor`

          Whether the session's primary thread can consult an advisor model.

          - `BetaManagedAgentsMultiagentAdvisorEnabled object`

            The session's primary thread can consult `model` mid-turn.

            - `type: "enabled"`

            - `model: string`

              The advisor model id.

          - `BetaManagedAgentsMultiagentAdvisorDisabled object`

            The agent has no advisor.

            - `type: "disabled"`

        - `subagents: BetaManagedAgentsSessionMultiagentSubagents`

          Whether the agent can spawn session threads.

          - `BetaManagedAgentsSessionMultiagentSubagentsEnabled object`

            The agent can spawn session threads.

            - `type: "enabled"`

            - `inline_agents: BetaManagedAgentsMultiagentInlineAgents`

              Whether the agent can define inline agents, which are not saved, when it spawns session threads.

              - `BetaManagedAgentsMultiagentInlineAgentsEnabled object`

                The agent can define inline agents.

                - `type: "enabled"`

              - `BetaManagedAgentsMultiagentInlineAgentsDisabled object`

                The agent cannot define inline agents.

                - `type: "disabled"`

            - `predefined_agents: array of BetaManagedAgentsSessionThreadAgent`

              Full `agent` definitions of the predefined agents, which are saved agents that this agent can spawn as session threads.

              - `type: "agent"`

              - `id: string`

              - `description: string or null`

              - `execution_identity: BetaManagedAgentsExecutionIdentity`

                Execution principal snapshotted from the agent at session creation. Always present; `{"type": "service_account"}` when runs carry no customer-named principal.

              - `mcp_servers: array of BetaManagedAgentsMCPServerURLDefinition`

              - `model: BetaManagedAgentsModelConfig`

                Model identifier and configuration.

              - `name: string`

              - `skills: array of BetaManagedAgentsAnthropicSkill or BetaManagedAgentsCustomSkill`

              - `system: string or null`

              - `tools: array of BetaManagedAgentsAgentToolset20260401 or BetaManagedAgentsMCPToolset or BetaManagedAgentsCustomTool`

              - `version: number`

                format: int32

          - `BetaManagedAgentsMultiagentSubagentsDisabled object`

            The agent cannot spawn session threads.

            - `type: "disabled"`

        - `workflows: BetaManagedAgentsSessionMultiagentWorkflows`

          Whether the agent can start workflow runs.

          - `BetaManagedAgentsSessionMultiagentWorkflowsEnabled object`

            The agent can start workflow runs.

            - `type: "enabled"`

            - `inline_agents: BetaManagedAgentsMultiagentInlineAgents`

              Whether a run's plan can define inline agents, which are not saved.

            - `predefined_agents: array of BetaManagedAgentsSessionThreadAgent`

              Full `agent` definitions of the predefined agents, which are saved agents that a run's plan can use.

              - `type: "agent"`

              - `id: string`

              - `description: string or null`

              - `execution_identity: BetaManagedAgentsExecutionIdentity`

                Execution principal snapshotted from the agent at session creation. Always present; `{"type": "service_account"}` when runs carry no customer-named principal.

              - `mcp_servers: array of BetaManagedAgentsMCPServerURLDefinition`

              - `model: BetaManagedAgentsModelConfig`

                Model identifier and configuration.

              - `name: string`

              - `skills: array of BetaManagedAgentsAnthropicSkill or BetaManagedAgentsCustomSkill`

              - `system: string or null`

              - `tools: array of BetaManagedAgentsAgentToolset20260401 or BetaManagedAgentsMCPToolset or BetaManagedAgentsCustomTool`

              - `version: number`

                format: int32

          - `BetaManagedAgentsMultiagentWorkflowsDisabled object`

            The agent cannot start workflow runs.

            - `type: "disabled"`

    - `name: string`

    - `skills: array of BetaManagedAgentsAnthropicSkill or BetaManagedAgentsCustomSkill`

      - `BetaManagedAgentsAnthropicSkill object`

        A resolved Anthropic-managed skill.

      - `BetaManagedAgentsCustomSkill object`

        A resolved user-created custom skill.

    - `system: string or null`

    - `tools: array of BetaManagedAgentsAgentToolset20260401 or BetaManagedAgentsMCPToolset or BetaManagedAgentsCustomTool`

      - `BetaManagedAgentsAgentToolset20260401 object`

      - `BetaManagedAgentsMCPToolset object`

      - `BetaManagedAgentsCustomTool object`

        A custom tool as returned in API responses.

    - `version: number`

      format: int32

  - `archived_at: string or null`

    When the session was archived. Null if not archived.

    format: date-time

  - `async_tools: BetaManagedAgentsSessionAsyncTools`

    Whether the agent can keep working and respond to messages while its tool calls run.

    - `BetaManagedAgentsSessionAsyncToolsEnabled object`

      The agent can keep working while its tool calls run.

      - `type: "enabled"`

    - `BetaManagedAgentsSessionAsyncToolsDisabled object`

      The agent waits for the results of its tool calls before resuming work.

      - `type: "disabled"`

  - `budget: BetaManagedAgentsBudgetLimit or null`

    The session's enforced spend ceiling, or null when no budget is set.

    - `type: "limit"`

    - `max_list_cost: BetaMonetaryAmount`

      Maximum list cost the session may accrue. List price is used regardless of any negotiated discount, so the cap fires at or before the actual charge.

      - `amount: string`

        Amount in minor units of the currency, as an integer decimal string with no leading zeros: "2500" is $25.00 and "50" is fifty cents. A string rather than a number so no float rounding is ever applied.

        maxLength: 19, pattern: ^(0|[1-9]\d*)$

      - `currency: BetaCurrency`

        Uppercase ISO-4217 currency code. `USD` is the only currency currently supported; the accepted set is closed and grows only when a new currency is priced.

  - `created_at: string`

    A timestamp in RFC 3339 format

    format: date-time

  - `environment_id: string`

  - `metadata: map[string]`

  - `outcome_evaluations: array of BetaManagedAgentsOutcomeEvaluationResource`

    Per-outcome evaluation state. One entry per `define_outcome` event sent to the session.

    - `type: "outcome_evaluation"`

    - `completed_at: string or null`

      When the outcome reached a terminal result. Null while `pending`/`running`/`evaluating`.

      format: date-time

    - `description: string`

      What the agent should produce.

    - `explanation: string or null`

      Grader's verdict text from the most recent evaluation. For `satisfied`, explains why criteria are met; for `needs_revision` (intermediate), what's missing; for `failed`, why unrecoverable.

    - `iteration: number`

      0-indexed revision cycle the outcome is currently on.

      format: int32

    - `outcome_id: string`

      Server-generated outc_ ID for this outcome.

    - `result: string`

      Current evaluation state. `pending` before the agent begins work; `running` while producing or revising; `evaluating` while the grader scores; `satisfied`/`max_iterations_reached`/`failed`/`interrupted` are terminal.

  - `resources: array of BetaManagedAgentsSessionResource`

    - `BetaManagedAgentsGitHubRepositoryResource object`

      - `type: "github_repository"`

      - `id: string`

      - `created_at: string`

        A timestamp in RFC 3339 format

        format: date-time

      - `mount_path: string`

      - `updated_at: string`

        A timestamp in RFC 3339 format

        format: date-time

      - `url: string`

      - `checkout: optional BetaManagedAgentsBranchCheckout or BetaManagedAgentsCommitCheckout or null`

        - `BetaManagedAgentsBranchCheckout object`

          - `type: "branch"`

          - `name: string`

            Branch name to check out.

            minLength: 1, maxLength: 255

        - `BetaManagedAgentsCommitCheckout object`

          - `type: "commit"`

          - `sha: string`

            Full commit SHA to check out.

            minLength: 7, maxLength: 64, pattern: ^[0-9a-fA-F]+$

    - `BetaManagedAgentsFileResource object`

      - `type: "file"`

      - `id: string`

      - `created_at: string`

        A timestamp in RFC 3339 format

        format: date-time

      - `file_id: string`

      - `mount_path: string`

      - `updated_at: string`

        A timestamp in RFC 3339 format

        format: date-time

    - `BetaManagedAgentsMemoryStoreResource object`

      A memory store attached to an agent session.

      - `type: "memory_store"`

      - `memory_store_id: string`

        The memory store ID (memstore_...). Must belong to the caller's organization and workspace.

        pattern: ^memstore_[a-zA-Z0-9_]+$

      - `access: optional "read_write" or "read_only" or null`

        Access mode for the mounted store. Defaults to `read_write`. `read_only` mounts the store as a read-only filesystem.

        - `"read_write"`

        - `"read_only"`

      - `description: optional string`

        Description of the memory store, snapshotted at attach time. Rendered into the agent's system prompt. Empty string when the store has no description.

      - `instructions: optional string or null`

        Per-attachment guidance for the agent on how to use this store. Rendered into the memory section of the system prompt. Max 4096 chars.

        maxLength: 4096

      - `mount_path: optional string or null`

        Filesystem path where the store is mounted in the session container, e.g. /mnt/memory/user-preferences. Derived from the store's name. Output-only.

      - `name: optional string or null`

        Display name of the memory store, snapshotted at attach time. Later edits to the store's name do not propagate to this resource.

  - `stats: BetaManagedAgentsSessionStats`

    Timing statistics for the session.

    - `active_seconds: optional number`

      Cumulative time in seconds the session spent in `running` status. Excludes idle time.

      format: double

    - `duration_seconds: optional number`

      Elapsed time since session creation in seconds. For terminated sessions, frozen at the final update.

      format: double

  - `status: "rescheduling" or "running" or "idle" or "terminated"`

    - `"rescheduling"`

      Transient error occurred, retrying automatically.

    - `"running"`

      Agent is actively executing.

    - `"idle"`

      Agent is waiting for input, including user messages or tool confirmations. Sessions start in idle.

    - `"terminated"`

      Session has ended, either due to an error or completion.

  - `title: string or null`

  - `updated_at: string`

    A timestamp in RFC 3339 format

    format: date-time

  - `usage: BetaManagedAgentsSessionUsage`

    Cumulative token usage for the session.

    - `active_seconds: optional number`

      Cumulative time in seconds during which the session had at least one thread in running status. Overlapping activity from concurrent threads is counted once, unlike `stats.active_seconds`, which sums each thread's own active time. This is the duration the session's runtime cost is priced on.

      format: double

    - `cache_creation: optional BetaManagedAgentsCacheCreationUsage`

      Tokens used to create prompt cache entries, broken down by cache TTL.

      - `ephemeral_1h_input_tokens: optional number`

        Tokens used to create 1-hour ephemeral cache entries.

        format: int64

      - `ephemeral_5m_input_tokens: optional number`

        Tokens used to create 5-minute ephemeral cache entries.

        format: int64

    - `cache_read_input_tokens: optional number`

      Total tokens read from prompt cache.

      format: int64

    - `input_tokens: optional number`

      Total input tokens consumed across all turns.

      format: int64

    - `list_cost: optional BetaMonetaryAmount or null`

      Cumulative list cost of the session across all turns, priced at public list rates. Absent until cost tracking is available for the session.

    - `output_tokens: optional number`

      Total output tokens generated across all turns.

      format: int64

    - `server_tool_use: optional BetaManagedAgentsServerToolUsage or null`

      Cumulative server-executed tool usage across all turns. Absent until server-tool tracking is available for the session.

      - `web_fetch_requests: optional number`

        Number of server-executed web fetch requests.

        format: int32

      - `web_search_requests: optional number`

        Number of server-executed web search requests.

        format: int32

  - `vault_ids: array of string`

    Vault IDs attached to the session at creation. Empty when no vaults were supplied.

  - `deployment_id: optional string or null`

    Deployment ID when the session was created from a deployment reference. Null otherwise.

- `next_page: optional string or null`

  Opaque cursor for the next page. Null when no more results.

- `prev_page: optional string or null`

  Opaque cursor for the previous page. Null when on the first page. Pass as the `page` parameter to navigate backward.

## Example

```bash
curl https://api.anthropic.com/v1/sessions \
    -H 'anthropic-version: 2026-10-21' \
    -H 'anthropic-beta: managed-agents-2026-04-01' \
    -H "Authorization: Bearer $ANTHROPIC_API_KEY"
```

### Response (200)

```json
{
  "data": [
    {
      "id": "sesn_011CZkZAtmR3yMPDzynEDxu7",
      "agent": {
        "id": "agent_011CZkYpogX7uDKUyvBTophP",
        "description": "A general-purpose starter agent.",
        "execution_identity": {
          "type": "service_account"
        },
        "mcp_servers": [
          {
            "name": "example-mcp",
            "type": "url",
            "url": "https://example-server.modelcontextprotocol.io/sse"
          }
        ],
        "model": {
          "id": "claude-opus-5-5",
          "effort": {
            "type": "low"
          },
          "inference_geo": "inference_geo",
          "speed": "standard"
        },
        "multiagent": null,
        "name": "My First Agent",
        "skills": [
          {
            "skill_id": "xlsx",
            "type": "anthropic",
            "version": "1"
          },
          {
            "skill_id": "skill_011CZkZFNu9hAbo3jZPRgTmx",
            "type": "custom",
            "version": "2"
          }
        ],
        "system": "You are a general-purpose agent that can research, write code, run commands, and use connected tools to complete the user's task end to end.",
        "tools": [
          {
            "configs": [],
            "default_config": {
              "enabled": true,
              "permission_policy": {
                "type": "always_ask"
              }
            },
            "type": "agent_toolset_20260401"
          }
        ],
        "type": "agent",
        "version": 1
      },
      "archived_at": null,
      "async_tools": {
        "type": "disabled"
      },
      "budget": null,
      "created_at": "2026-03-15T10:00:00Z",
      "environment_id": "env_011CZkZ9X2dpNyB7HsEFoRfW",
      "metadata": {},
      "outcome_evaluations": [
        {
          "completed_at": "2026-03-15T10:02:31Z",
          "description": "Produce a 2-page summary as summary.md",
          "explanation": "All five sections present with inline citations.",
          "iteration": 0,
          "outcome_id": "outc_011CZkZRSw2kEfs6ncTVmjxP",
          "result": "satisfied",
          "type": "outcome_evaluation"
        }
      ],
      "resources": [
        {
          "id": "sesrsc_011CZkZBJq5dWxk9fVLNcPht",
          "created_at": "2026-03-15T10:00:00Z",
          "file_id": "file_011CNha8iCJcU1wXNR6q4V8w",
          "mount_path": "/uploads/receipt.pdf",
          "type": "file",
          "updated_at": "2026-03-15T10:00:00Z"
        },
        {
          "id": "sesrsc_011CZkZCKr6eXym1gWMPdQiu",
          "created_at": "2026-03-15T10:00:00Z",
          "mount_path": "/workspace/example-repo",
          "type": "github_repository",
          "updated_at": "2026-03-15T10:00:00Z",
          "url": "https://github.com/example-org/example-repo",
          "checkout": {
            "name": "main",
            "type": "branch"
          }
        }
      ],
      "stats": {
        "active_seconds": 0,
        "duration_seconds": 0
      },
      "status": "idle",
      "title": "Order #1234 inquiry",
      "type": "session",
      "updated_at": "2026-03-15T10:00:00Z",
      "usage": {
        "active_seconds": 0,
        "cache_creation": {
          "ephemeral_1h_input_tokens": 0,
          "ephemeral_5m_input_tokens": 0
        },
        "cache_read_input_tokens": 0,
        "input_tokens": 0,
        "list_cost": {
          "amount": "2500",
          "currency": "USD"
        },
        "output_tokens": 0,
        "server_tool_use": {
          "web_fetch_requests": 0,
          "web_search_requests": 3
        }
      },
      "vault_ids": [
        "vlt_011CZkZDLs7fYzm1hXNPeRjv"
      ],
      "deployment_id": "deployment_id"
    }
  ],
  "next_page": "page_MjAyNS0wNS0xNFQwMDowMDowMFo=",
  "prev_page": "page_MjAyNS0wNS0xM1QwMDowMDowMFo="
}
```

## Example (Claude Platform on AWS)

```bash
curl https://aws-external-anthropic.$AWS_REGION.api.aws/v1/sessions \
    -H 'anthropic-version: 2026-10-21' \
    -H 'anthropic-beta: managed-agents-2026-04-01' \
    --aws-sigv4 "aws:amz:$AWS_REGION:aws-external-anthropic" \
    --user "$AWS_ACCESS_KEY_ID:$AWS_SECRET_ACCESS_KEY" \
    -H "x-amz-security-token: $AWS_SESSION_TOKEN" \
    -H "anthropic-workspace-id: $ANTHROPIC_AWS_WORKSPACE_ID"
```

## Example (Google Cloud, Anthropic managed)

```bash
curl https://claude.googleapis.com/v1/projects/$ANTHROPIC_GOOGLE_CLOUD_PROJECT/locations/global/workspaces/$ANTHROPIC_GOOGLE_CLOUD_WORKSPACE_ID/invoke/v1/sessions \
    -H 'anthropic-version: 2026-10-21' \
    -H 'anthropic-beta: managed-agents-2026-04-01' \
    -H "Authorization: Bearer $(gcloud auth application-default print-access-token)"
```