---
title: List Skill Versions
url: https://platform.claude.com/docs/en/api/beta/skills/versions/list
---

# List Skill Versions

**GET** `/v1/skills/{skill_id}/versions`

List Skill Versions

## Path parameters

- `skill_id: string`

  Unique identifier for the skill.

  The format and length of IDs may change over time.

## Query parameters

- `limit: optional number`

  Number of results to return per page.

  Ranges from `1` to `1000`. Defaults to `20`.

  default: 20, minimum: 1, maximum: 1000

- `page: optional string`

  Optionally set to the `next_page` token from the previous response.

## Headers

- `"anthropic-version": optional string`

  The version of the Claude API you want to use.

  Read more about versioning and our version history [here](https://platform.claude.com/docs/en/api/versioning?sdk=http).

- `"anthropic-beta": optional array of AnthropicBeta`

  Optional header to specify the beta version(s) you want to use.

  - `string`

  - `"computer-use-2024-10-22"`

  - `"computer-use-2025-01-24"`

  - `"output-128k-2025-02-19"`

  - `"mcp-client-2025-04-04"`

  - `"mcp-client-2025-11-20"`

  - `"dev-full-thinking-2025-05-14"`

  - `"interleaved-thinking-2025-05-14"`

  - `"code-execution-2025-05-22"`

  - `"context-1m-2025-08-07"`

  - `"context-management-2025-06-27"`

  - `"model-context-window-exceeded-2025-08-26"`

  - `"fast-mode-2026-02-01"`

  - `"output-300k-2026-03-24"`

  - `"user-profiles-2026-03-24"`

  - `"user-profiles-2026-08-18"`

  - `"user-profiles-2026-09-04"`

  - `"advisor-tool-2026-03-01"`

  - `"managed-agents-2026-04-01"`

  - `"dreaming-2026-04-21"`

  - `"thinking-token-count-2026-05-13"`

  - `"server-side-fallback-2026-06-01"`

  - `"server-side-fallback-2026-07-01"`

  - `"fallback-credit-2026-06-01"`

  - `"fallback-credit-2026-07-01"`

  - `"agent-memory-2026-07-22"`

  - `"mid-conversation-tool-changes-2026-07-01"`

  - `"compact-2026-01-12"`

  - `"computer-use-2025-11-24"`

  - `"mcp-tunnels-2026-06-22"`

  - `"structured-outputs-2025-11-13"`

  - `"task-budgets-2026-03-13"`

  - `"thinking-display-updates-2026-08-18"`

  - `"mid-conversation-output-config-2026-07-01"`

  - `"thinking-binding-controls-2026-08-01"`

  - `"mid-conversation-system-clear-at-2026-08-21"`

  - `"compact-2026-09-04"`

  - `"inline-tools-2026-09-15"`

  - `"mcp-client-2026-09-15"`

  - `"ce-plugins-2026-09-01"`

  - `"spend-limit-reads-2026-09-26"`

  - `"telemetry-destinations-2026-08-11"`

  - `"webhooks-2026-10-07"`

  - `"admin-user-sign-out-2026-10-08"`

  - `"message-threads-2026-08-12"`

  - `"analytics-usage-cost-2026-08-24"`

  - `"experimental-claude-tag-2026-10-21"`

  - `"admin-ip-allowlist-2026-10-22"`

  - `"ce-claude-code-managed-settings-2026-10-06"`

  - `"ce-connectors-2026-09-16"`

  - `"ce-project-tags-2026-10-09"`

  - `"efs-2026-10-01"`

  - `"google-managed-data-controls-2026-09-01"`

  - `"mcp-client-2026-11-21"`

  - `"platform-efs-attestation-2026-11-05"`

  - `"resumption-2026-10-08"`

  - `"thinking-display-titles-2026-12-01"`

  - `"user-profiles-billing-2026-10-01"`

- `"anthropic-workspace-id": optional string`

  Optional header to select the Workspace for this request. The value is a Workspace ID (for example, `wrkspc_011CZkZaBF1tNoB5wlCeusgy`).

  Only needed for credentials that can act on more than one Workspace. A credential that belongs to a specific Workspace may omit it; if sent, it must match that Workspace.

## Returns

- `data: array of BetaSkillVersion`

  List of skills.

  - `type: "skill_version"`

    Object type.

    For Skill Versions, this is always `"skill_version"`.

    default: skill_version

  - `id: string`

    Unique identifier for this Skill Version. The id addresses the version in
    paths and pins it in references.

  - `created_at: string`

    ISO 8601 timestamp of when the skill was created.

    format: date-time

  - `description: string`

    Description of the skill version.

    This is extracted from the SKILL.md file in the skill upload.

  - `name: string`

    The Skill's immutable kebab-case slug, set at creation from the first
    upload's SKILL.md frontmatter `name` (or its enclosing directory). Every
    later upload must resolve to the same value. Also the top-level directory
    of the Skill's mounted files and the base name of a downloaded archive.

  - `skill_id: string`

    Unique identifier for the skill.

    The format and length of IDs may change over time.

- `next_page: string or null`

  Token for fetching the next page of results.

  If `null`, there are no more results available. Pass this value to the `page` parameter in the next request to get the next page.

## Errors

Any method can also return the general [HTTP errors](https://platform.claude.com/docs/en/api/errors?sdk=http).

Each code below is the value of `error.details.error_code` in the response body.

- `claude_code_key_creator_not_member` (HTTP status 400)

  The API key belongs to the Claude Code workspace, and the user who created it is no longer a member of the organization or of that workspace.

- `organization_on_hold` (HTTP status 400)

  Anthropic has disabled the organization for trust and safety reasons. An organization disabled for any other reason, such as billing, does not get this code. `appeal_url`, when present, is where the organization can appeal.

## Example

```bash
curl https://api.anthropic.com/v1/skills/$SKILL_ID/versions \
    -H 'anthropic-version: 2026-10-21' \
    -H "Authorization: Bearer $ANTHROPIC_API_KEY"
```

### Response (200)

```json
{
  "data": [
    {
      "id": "id",
      "created_at": "2024-10-30T23:58:27.427722Z",
      "description": "description",
      "name": "name",
      "skill_id": "skill_01JAbcdefghijklmnopqrstuvw",
      "type": "skill_version"
    }
  ],
  "next_page": "next_page"
}
```

## Example (Claude Platform on AWS)

```bash
curl https://aws-external-anthropic.$AWS_REGION.api.aws/v1/skills/$SKILL_ID/versions \
    -H 'anthropic-version: 2026-10-21' \
    --aws-sigv4 "aws:amz:$AWS_REGION:aws-external-anthropic" \
    --user "$AWS_ACCESS_KEY_ID:$AWS_SECRET_ACCESS_KEY" \
    -H "x-amz-security-token: $AWS_SESSION_TOKEN" \
    -H "anthropic-workspace-id: $ANTHROPIC_AWS_WORKSPACE_ID"
```

## Example (Google Cloud, Anthropic managed)

```bash
curl https://claude.googleapis.com/v1/projects/$ANTHROPIC_GOOGLE_CLOUD_PROJECT/locations/global/workspaces/$ANTHROPIC_GOOGLE_CLOUD_WORKSPACE_ID/invoke/v1/skills/$SKILL_ID/versions \
    -H 'anthropic-version: 2026-10-21' \
    -H "Authorization: Bearer $(gcloud auth application-default print-access-token)"
```

## Example (Microsoft Foundry)

```bash
curl https://$ANTHROPIC_FOUNDRY_RESOURCE.services.ai.azure.com/anthropic/v1/skills/$SKILL_ID/versions \
    -H 'anthropic-version: 2026-10-21' \
    -H "api-key: $ANTHROPIC_FOUNDRY_API_KEY"
```