---
title: List Skills
url: https://platform.claude.com/docs/en/api/beta/skills/list
---

# List Skills

**GET** `/v1/skills`

List Skills

## Query parameters

- `limit: optional number`

  Number of results to return per page.

  Ranges from `1` to `1000`. Defaults to `20`.

  default: 20, minimum: 1, maximum: 1000

- `page: optional string`

  Pagination token for fetching a specific page of results.

  Pass the value from a previous response's `next_page` field to get the next page of results.

- `source: optional string`

  Filter skills by source.

  If provided, only skills from the specified source will be returned:

  * `"custom"`: only return user-created skills
  * `"anthropic"`: only return Anthropic-created skills

## Headers

- `"anthropic-version": optional string`

  The version of the Claude API you want to use.

  Read more about versioning and our version history [here](https://platform.claude.com/docs/en/api/versioning?sdk=http).

- `"anthropic-beta": optional array of AnthropicBeta`

  Optional header to specify the beta version(s) you want to use.

  - `string`

  - `"computer-use-2024-10-22"`

  - `"computer-use-2025-01-24"`

  - `"output-128k-2025-02-19"`

  - `"mcp-client-2025-04-04"`

  - `"mcp-client-2025-11-20"`

  - `"dev-full-thinking-2025-05-14"`

  - `"interleaved-thinking-2025-05-14"`

  - `"code-execution-2025-05-22"`

  - `"context-1m-2025-08-07"`

  - `"context-management-2025-06-27"`

  - `"model-context-window-exceeded-2025-08-26"`

  - `"fast-mode-2026-02-01"`

  - `"output-300k-2026-03-24"`

  - `"user-profiles-2026-03-24"`

  - `"user-profiles-2026-08-18"`

  - `"user-profiles-2026-09-04"`

  - `"advisor-tool-2026-03-01"`

  - `"managed-agents-2026-04-01"`

  - `"dreaming-2026-04-21"`

  - `"thinking-token-count-2026-05-13"`

  - `"server-side-fallback-2026-06-01"`

  - `"server-side-fallback-2026-07-01"`

  - `"fallback-credit-2026-06-01"`

  - `"fallback-credit-2026-07-01"`

  - `"agent-memory-2026-07-22"`

  - `"mid-conversation-tool-changes-2026-07-01"`

  - `"compact-2026-01-12"`

  - `"computer-use-2025-11-24"`

  - `"mcp-tunnels-2026-06-22"`

  - `"structured-outputs-2025-11-13"`

  - `"task-budgets-2026-03-13"`

  - `"thinking-display-updates-2026-08-18"`

  - `"mid-conversation-output-config-2026-07-01"`

  - `"thinking-binding-controls-2026-08-01"`

  - `"mid-conversation-system-clear-at-2026-08-21"`

  - `"compact-2026-09-04"`

  - `"inline-tools-2026-09-15"`

  - `"mcp-client-2026-09-15"`

  - `"ce-plugins-2026-09-01"`

  - `"spend-limit-reads-2026-09-26"`

  - `"telemetry-destinations-2026-08-11"`

  - `"webhooks-2026-10-07"`

  - `"admin-user-sign-out-2026-10-08"`

  - `"message-threads-2026-08-12"`

  - `"analytics-usage-cost-2026-08-24"`

  - `"experimental-claude-tag-2026-10-21"`

  - `"admin-ip-allowlist-2026-10-22"`

  - `"ce-claude-code-managed-settings-2026-10-06"`

  - `"ce-connectors-2026-09-16"`

  - `"ce-project-tags-2026-10-09"`

  - `"efs-2026-10-01"`

  - `"google-managed-data-controls-2026-09-01"`

  - `"mcp-client-2026-11-21"`

  - `"platform-efs-attestation-2026-11-05"`

  - `"resumption-2026-10-08"`

  - `"thinking-display-titles-2026-12-01"`

  - `"user-profiles-billing-2026-10-01"`

- `"anthropic-workspace-id": optional string`

  Optional header to select the Workspace for this request. The value is a Workspace ID (for example, `wrkspc_011CZkZaBF1tNoB5wlCeusgy`).

  Only needed for credentials that can act on more than one Workspace. A credential that belongs to a specific Workspace may omit it; if sent, it must match that Workspace.

## Returns

- `data: array of BetaSkill`

  List of skills.

  - `type: "skill"`

    Object type.

    For Skills, this is always `"skill"`.

    default: skill

  - `id: string`

    Unique identifier for the skill.

    The format and length of IDs may change over time.

  - `created_at: string`

    ISO 8601 timestamp of when the skill was created.

    format: date-time

  - `display_name: string`

    Human-readable, single-line label for the Skill. Maximum 255 characters.
    Always set: derived from the SKILL.md frontmatter `name` when omitted at
    creation. Not unique.

  - `latest_version_id: string`

    ID of the newest Skill Version — what `latest` references resolve to. Always set: a Skill holds at least one version.

  - `source: BetaSkillSource`

    Where the Skill comes from.

    Possible values:

    * `"custom"`: authored by the platform user; private to their workspace
    * `"anthropic"`: published by Anthropic; shared and read-only
    * `"anthropic_example"`: Anthropic-published sample Skill
    * `"plugin"`: resolved from an installed plugin

    - `type: "custom" or "anthropic" or "anthropic_example" or "plugin"`

      Where the Skill comes from.

      Possible values:

      * `"custom"`: authored by the platform user; private to their workspace
      * `"anthropic"`: published by Anthropic; shared and read-only
      * `"anthropic_example"`: Anthropic-published sample Skill
      * `"plugin"`: resolved from an installed plugin

      - `"custom"`

      - `"anthropic"`

      - `"anthropic_example"`

      - `"plugin"`

  - `updated_at: string`

    ISO 8601 timestamp of when the skill was last updated.

    format: date-time

- `next_page: string or null`

  Token for fetching the next page of results.

  If `null`, there are no more results available. Pass this value to the `page` parameter in the next request to get the next page.

## Errors

Any method can also return the general [HTTP errors](https://platform.claude.com/docs/en/api/errors?sdk=http).

Each code below is the value of `error.details.error_code` in the response body.

- `claude_code_key_creator_not_member` (HTTP status 400)

  The API key belongs to the Claude Code workspace, and the user who created it is no longer a member of the organization or of that workspace.

- `organization_on_hold` (HTTP status 400)

  Anthropic has disabled the organization for trust and safety reasons. An organization disabled for any other reason, such as billing, does not get this code. `appeal_url`, when present, is where the organization can appeal.

## Example

```bash
curl https://api.anthropic.com/v1/skills \
    -H 'anthropic-version: 2026-10-21' \
    -H "Authorization: Bearer $ANTHROPIC_API_KEY"
```

### Response (200)

```json
{
  "data": [
    {
      "id": "skill_01JAbcdefghijklmnopqrstuvw",
      "created_at": "2024-10-30T23:58:27.427722Z",
      "display_name": "display_name",
      "latest_version_id": "latest_version_id",
      "source": {
        "type": "custom"
      },
      "type": "skill",
      "updated_at": "2024-10-30T23:58:27.427722Z"
    }
  ],
  "next_page": "next_page"
}
```

## Example (Claude Platform on AWS)

```bash
curl https://aws-external-anthropic.$AWS_REGION.api.aws/v1/skills \
    -H 'anthropic-version: 2026-10-21' \
    --aws-sigv4 "aws:amz:$AWS_REGION:aws-external-anthropic" \
    --user "$AWS_ACCESS_KEY_ID:$AWS_SECRET_ACCESS_KEY" \
    -H "x-amz-security-token: $AWS_SESSION_TOKEN" \
    -H "anthropic-workspace-id: $ANTHROPIC_AWS_WORKSPACE_ID"
```

## Example (Google Cloud, Anthropic managed)

```bash
curl https://claude.googleapis.com/v1/projects/$ANTHROPIC_GOOGLE_CLOUD_PROJECT/locations/global/workspaces/$ANTHROPIC_GOOGLE_CLOUD_WORKSPACE_ID/invoke/v1/skills \
    -H 'anthropic-version: 2026-10-21' \
    -H "Authorization: Bearer $(gcloud auth application-default print-access-token)"
```

## Example (Microsoft Foundry)

```bash
curl https://$ANTHROPIC_FOUNDRY_RESOURCE.services.ai.azure.com/anthropic/v1/skills \
    -H 'anthropic-version: 2026-10-21' \
    -H "api-key: $ANTHROPIC_FOUNDRY_API_KEY"
```