---
title: List Slack Channels
url: https://platform.claude.com/docs/en/api/beta/organization/claude_tag/slack_channels/list
---

# List Slack Channels

**GET** `/v1/organizations/claude_tag/slack_channels`

List the set-up Slack channels of one Slack workspace, newest first by `created_at`. A channel that is not set up is not listed: Slack holds the full list of a workspace's channels. Pass `slack_channel_id` as well to look one channel up by its Slack identifiers: `data` then holds that channel, or is empty when it is not set up, and `limit` and `page` are ignored. A workspace that the organization owns only through a Slack Enterprise Grid returns 404 until it is set up. With `include_inherited=true` each channel's `settings` holds what applies in it, and the request fails with 503 rather than resolve against a settings level that could not be read. A `page` cursor resumes only a request with the same `include_inherited`.

## Query parameters

- `slack_workspace_id: string`

  The Slack workspace whose channels to list: Slack's identifier for it, as in the channel object's `slack.workspace_id`, not the workspace object's `id`.

- `include_inherited: optional boolean`

  When `true`, `settings` holds what applies in each channel once the settings levels above it are taken into account, and every member of `sources` names the level a value comes from. When `false` or left out, `settings` holds what each channel itself stores.

- `limit: optional number`

  Number of items to return per page, between 1 and 100. Defaults to 20.

  format: int32, maximum: 100

- `page: optional string`

  Opaque cursor from a previous response's `next_page`.

- `slack_channel_id: optional string`

  Slack's identifier for one channel of that workspace, as in the channel object's `slack.channel_id`. It is not the channel object's `id`. With it `data` holds that channel alone, or nothing when the channel is not set up.

## Headers

- `"anthropic-version": optional string`

  The version of the Claude API you want to use.

  Read more about versioning and our version history [here](https://platform.claude.com/docs/en/api/versioning?sdk=http).

- `"anthropic-beta": optional array of AnthropicBeta`

  This endpoint is in beta: requests must send `experimental-claude-tag-2026-10-21` in this header.

  - `string`

  - `"computer-use-2024-10-22"`

  - `"computer-use-2025-01-24"`

  - `"output-128k-2025-02-19"`

  - `"mcp-client-2025-04-04"`

  - `"mcp-client-2025-11-20"`

  - `"dev-full-thinking-2025-05-14"`

  - `"interleaved-thinking-2025-05-14"`

  - `"code-execution-2025-05-22"`

  - `"context-1m-2025-08-07"`

  - `"context-management-2025-06-27"`

  - `"model-context-window-exceeded-2025-08-26"`

  - `"fast-mode-2026-02-01"`

  - `"output-300k-2026-03-24"`

  - `"user-profiles-2026-03-24"`

  - `"user-profiles-2026-08-18"`

  - `"user-profiles-2026-09-04"`

  - `"advisor-tool-2026-03-01"`

  - `"managed-agents-2026-04-01"`

  - `"dreaming-2026-04-21"`

  - `"thinking-token-count-2026-05-13"`

  - `"server-side-fallback-2026-06-01"`

  - `"server-side-fallback-2026-07-01"`

  - `"fallback-credit-2026-06-01"`

  - `"fallback-credit-2026-07-01"`

  - `"agent-memory-2026-07-22"`

  - `"mid-conversation-tool-changes-2026-07-01"`

  - `"compact-2026-01-12"`

  - `"computer-use-2025-11-24"`

  - `"mcp-tunnels-2026-06-22"`

  - `"structured-outputs-2025-11-13"`

  - `"task-budgets-2026-03-13"`

  - `"thinking-display-updates-2026-08-18"`

  - `"mid-conversation-output-config-2026-07-01"`

  - `"thinking-binding-controls-2026-08-01"`

  - `"mid-conversation-system-clear-at-2026-08-21"`

  - `"compact-2026-09-04"`

  - `"inline-tools-2026-09-15"`

  - `"mcp-client-2026-09-15"`

  - `"ce-plugins-2026-09-01"`

  - `"spend-limit-reads-2026-09-26"`

  - `"telemetry-destinations-2026-08-11"`

  - `"webhooks-2026-10-07"`

  - `"admin-user-sign-out-2026-10-08"`

  - `"message-threads-2026-08-12"`

  - `"analytics-usage-cost-2026-08-24"`

  - `"experimental-claude-tag-2026-10-21"`

  - `"admin-ip-allowlist-2026-10-22"`

  - `"ce-claude-code-managed-settings-2026-10-06"`

  - `"ce-connectors-2026-09-16"`

  - `"ce-project-tags-2026-10-09"`

  - `"efs-2026-10-01"`

  - `"google-managed-data-controls-2026-09-01"`

  - `"mcp-client-2026-11-21"`

  - `"platform-efs-attestation-2026-11-05"`

  - `"resumption-2026-10-08"`

  - `"thinking-display-titles-2026-12-01"`

  - `"user-profiles-billing-2026-10-01"`

## Returns

- `data: array of BetaClaudeTagSlackChannel`

  Channels on this page, newest first.

  - `type: "slack_channel"`

  - `id: string`

    The channel's identifier. Starts with `slch_`. It does not change for as long as the channel is set up, with one exception: a channel that is not configured can get a new one. A channel that is removed and set up again also has a new one. The old one keeps returning 404; look the channel up by its Slack identifiers for the new one.

  - `created_at: string`

    Time the channel was set up, by whichever route. It does not change for as long as `id` does not.

    format: date-time

  - `settings: BetaClaudeTagSettings`

    What the channel itself stores or, with `include_inherited`, what applies in it. `sources` says which.

    - `enabled: boolean or null`

      Whether Claude is on. The nearest settings level that sets it decides.

    - `environment_id: string or null`

      The environment Claude's sessions run in, starting with `env_`, or the identifier of a self-hosted runner pool, starting with `ccpool_`. The nearest settings level that sets it decides.

    - `guest_policy: BetaClaudeTagGuestPolicy or null`

      What Claude does in a channel while a Slack guest is in it. The nearest settings level that sets it decides.

      - `BetaClaudeTagGuestPolicyAllow object`

        Claude answers in the channel.

        - `type: "allow"`

      - `BetaClaudeTagGuestPolicyRestrict object`

        Claude does not answer in the channel.

        - `type: "restrict"`

      - `BetaClaudeTagGuestPolicyChannelOnly object`

        Claude answers with only the Bundles attached to the channel itself.

        - `type: "channel_only"`

    - `instructions: string or null`

      Instructions for Claude. Instructions add up: the text of every settings level that sets it is joined, broadest first.

    - `model: string or null`

      The model Claude uses: a model identifier or the name of a model line. The nearest settings level that sets it decides. When none does, Claude uses the product's default model.

    - `reply_mode: BetaClaudeTagReplyMode or null`

      How Claude takes part in the channel. Only a channel stores one, and no settings level passes one on, so it is always null on a workspace. Null on a channel means the channel stores none yet: Claude then follows the reply mode chosen in Slack, if one was, else `automatic`. A stored reply mode can be changed but never cleared.

      - `BetaClaudeTagReplyModeAutomatic object`

        Claude reads along and joins in when it can help, and pauses on its own in quiet or busy channels.

        - `type: "automatic"`

      - `BetaClaudeTagReplyModeMentionOnly object`

        Claude replies only when it is @-mentioned.

        - `type: "mention_only"`

      - `BetaClaudeTagReplyModeAlwaysAwake object`

        Like `automatic`, but Claude never pauses on its own. Available where it is enabled for the channel.

        - `type: "always_awake"`

      - `BetaClaudeTagReplyModeThread object`

        Every new top-level message in the channel gets its own reply from Claude, in a thread under it. Available where it is enabled for the channel, and only once Claude has been used in the channel.

        - `type: "thread"`

  - `slack: BetaClaudeTagSlackChannelIdentifiers`

    Slack's own identifiers for the channel.

    - `channel_id: string`

      Slack's identifier for the channel, starting with `C` or `G`, such as `C0456EFGH`.

      minLength: 2, maxLength: 32

    - `workspace_id: string`

      Slack's identifier for the workspace the channel is in, starting with `T`, such as `T0123ABCD`.

      minLength: 2, maxLength: 32

  - `sources: BetaClaudeTagSettingSources`

    For each setting, the settings level its value in `settings` comes from.

    - `enabled: BetaClaudeTagSettingSource or null`

      The settings level `enabled` comes from.

      - `BetaClaudeTagSlackChannelSettingSource object`

        The value comes from the addressed Slack channel itself.

        - `type: "slack_channel"`

        - `slack_channel_id: string`

          The channel's identifier, starting with `slch_`.

      - `BetaClaudeTagSlackWorkspaceSettingSource object`

        The value comes from a Slack workspace of the organization.

        - `type: "slack_workspace"`

        - `slack_workspace_id: string`

          The workspace's identifier, starting with `slws_`.

      - `BetaClaudeTagSlackParentChannelSettingSource object`

        The value comes from the channel that a code channel was started from. A parent channel contributes `instructions` and `environment_id` only.

        - `type: "slack_parent_channel"`

        - `slack_channel_id: string`

          The parent channel's identifier, starting with `slch_`.

      - `BetaClaudeTagSlackDefaultSettingSource object`

        The value comes from the organization's Slack defaults, which have no identifier.

        - `type: "slack_default"`

      - `BetaClaudeTagDefaultSettingSource object`

        No settings level sets a value, and the built-in default applies.

        - `type: "default"`

      - `BetaClaudeTagSlackGridChannelSettingSource object`

        The value comes from the addressed channel as it is set up under another workspace of its Enterprise Grid: a channel shared across the Grid keeps one Slack channel identifier in every workspace that sees it.

        - `type: "slack_grid_channel"`

        - `slack: BetaClaudeTagSlackChannelIdentifiers`

          Slack's own identifiers for the channel under that other workspace.

    - `environment_id: BetaClaudeTagSettingSource or null`

      The settings level `environment_id` comes from.

    - `guest_policy: BetaClaudeTagSettingSource or null`

      The settings level `guest_policy` comes from.

    - `instructions: array of BetaClaudeTagSettingSource`

      Every settings level that contributes text to `instructions`, broadest first, in the order their text is joined. Empty when none does.

      - `BetaClaudeTagSlackChannelSettingSource object`

        The value comes from the addressed Slack channel itself.

      - `BetaClaudeTagSlackWorkspaceSettingSource object`

        The value comes from a Slack workspace of the organization.

      - `BetaClaudeTagSlackParentChannelSettingSource object`

        The value comes from the channel that a code channel was started from. A parent channel contributes `instructions` and `environment_id` only.

      - `BetaClaudeTagSlackDefaultSettingSource object`

        The value comes from the organization's Slack defaults, which have no identifier.

      - `BetaClaudeTagDefaultSettingSource object`

        No settings level sets a value, and the built-in default applies.

      - `BetaClaudeTagSlackGridChannelSettingSource object`

        The value comes from the addressed channel as it is set up under another workspace of its Enterprise Grid: a channel shared across the Grid keeps one Slack channel identifier in every workspace that sees it.

    - `model: BetaClaudeTagSettingSource or null`

      The settings level `model` comes from.

    - `reply_mode: BetaClaudeTagSettingSource or null`

      The settings level `reply_mode` comes from: the channel when it stores one. With `include_inherited=true` and no stored mode it is `default`.

  - `updated_at: string`

    Time Claude Tag's record of the channel last changed. It moves on every change to a setting, and can also move when something no response holds changes, so a later value says to read the channel again, not that a setting changed. Attaching or detaching a Bundle does not by itself move it.

    format: date-time

- `next_page: string or null`

  Cursor for the next page. Null on the last page.

## Errors

Any method can also return the general [HTTP errors](https://platform.claude.com/docs/en/api/errors?sdk=http).

Each code below is the value of `error.details.error_code` in the response body.

- `api_key_scope_missing` (HTTP status 403)

  The API key lacks the scope the request needs: `read:claude_tag` for a read, `write:claude_tag` for a change.

- `claude_tag_writes_not_enabled` (HTTP status 403)

  Changes through the Claude Tag API are not enabled for the organization.

- `compliance_configuration_restricted` (HTTP status 403)

  The organization's compliance configuration does not let Claude Tag store anything new.

- `organization_level_scoped_api_key_required` (HTTP status 403)

  The credential is not a scoped API key that is bound at the organization level.

## Example

```bash
curl -G https://api.anthropic.com/v1/organizations/claude_tag/slack_channels \
    -H 'anthropic-version: 2026-10-21' \
    -H 'anthropic-beta: experimental-claude-tag-2026-10-21' \
    -H "Authorization: Bearer $ANTHROPIC_API_KEY" \
    -d 'slack_workspace_id=slack_workspace_id'
```

### Response (200)

```json
{
  "data": [
    {
      "id": "id",
      "created_at": "2019-12-27T18:11:19.117Z",
      "settings": {
        "enabled": true,
        "environment_id": "environment_id",
        "guest_policy": {
          "type": "allow"
        },
        "instructions": "instructions",
        "model": "model",
        "reply_mode": {
          "type": "automatic"
        }
      },
      "slack": {
        "channel_id": "C0456EFGH",
        "workspace_id": "T0123ABCD"
      },
      "sources": {
        "enabled": {
          "slack_channel_id": "slack_channel_id",
          "type": "slack_channel"
        },
        "environment_id": {
          "slack_channel_id": "slack_channel_id",
          "type": "slack_channel"
        },
        "guest_policy": {
          "slack_channel_id": "slack_channel_id",
          "type": "slack_channel"
        },
        "instructions": [
          {
            "slack_channel_id": "slack_channel_id",
            "type": "slack_channel"
          }
        ],
        "model": {
          "slack_channel_id": "slack_channel_id",
          "type": "slack_channel"
        },
        "reply_mode": {
          "slack_channel_id": "slack_channel_id",
          "type": "slack_channel"
        }
      },
      "type": "slack_channel",
      "updated_at": "2019-12-27T18:11:19.117Z"
    }
  ],
  "next_page": "next_page"
}
```