---
title: List Slack Workspaces
url: https://platform.claude.com/docs/en/api/beta/organization/claude_tag/slack_workspaces/list
---

# List Slack Workspaces

**GET** `/v1/organizations/claude_tag/slack_workspaces`

List the set-up Slack workspaces the organization owns, newest first by `created_at`. Pass `slack_workspace_id` to look one workspace up by its Slack identifier: `data` then holds that workspace, or is empty when it is not set up. A workspace of a Slack Enterprise Grid the organization has connected returns 404 until it is set up. With `include_inherited=true` each workspace's `settings` holds what applies in it, and the request fails with 503 rather than resolve against a settings level that could not be read. A `page` cursor resumes only a request with the same `include_inherited`.

## Query parameters

- `include_inherited: optional boolean`

  When `true`, `settings` holds what applies in each workspace once the organization's Slack defaults are taken into account, and every member of `sources` names the level a value comes from. When `false` or left out, `settings` holds what each workspace itself stores.

- `limit: optional number`

  Number of items to return per page, between 1 and 100. Defaults to 20.

  format: int32, maximum: 100

- `page: optional string`

  Opaque cursor from a previous response's `next_page`.

- `slack_workspace_id: optional string`

  Slack's identifier for one workspace, as in the workspace object's `slack.workspace_id`, not its `id`. With it `data` holds that workspace alone, or nothing when it is not set up.

## Headers

- `"anthropic-version": optional string`

  The version of the Claude API you want to use.

  Read more about versioning and our version history [here](https://platform.claude.com/docs/en/api/versioning?sdk=http).

- `"anthropic-beta": optional array of AnthropicBeta`

  This endpoint is in beta: requests must send `experimental-claude-tag-2026-10-21` in this header.

  - `string`

  - `"computer-use-2024-10-22"`

  - `"computer-use-2025-01-24"`

  - `"output-128k-2025-02-19"`

  - `"mcp-client-2025-04-04"`

  - `"mcp-client-2025-11-20"`

  - `"dev-full-thinking-2025-05-14"`

  - `"interleaved-thinking-2025-05-14"`

  - `"code-execution-2025-05-22"`

  - `"context-1m-2025-08-07"`

  - `"context-management-2025-06-27"`

  - `"model-context-window-exceeded-2025-08-26"`

  - `"fast-mode-2026-02-01"`

  - `"output-300k-2026-03-24"`

  - `"user-profiles-2026-03-24"`

  - `"user-profiles-2026-08-18"`

  - `"user-profiles-2026-09-04"`

  - `"advisor-tool-2026-03-01"`

  - `"managed-agents-2026-04-01"`

  - `"dreaming-2026-04-21"`

  - `"thinking-token-count-2026-05-13"`

  - `"server-side-fallback-2026-06-01"`

  - `"server-side-fallback-2026-07-01"`

  - `"fallback-credit-2026-06-01"`

  - `"fallback-credit-2026-07-01"`

  - `"agent-memory-2026-07-22"`

  - `"mid-conversation-tool-changes-2026-07-01"`

  - `"compact-2026-01-12"`

  - `"computer-use-2025-11-24"`

  - `"mcp-tunnels-2026-06-22"`

  - `"structured-outputs-2025-11-13"`

  - `"task-budgets-2026-03-13"`

  - `"thinking-display-updates-2026-08-18"`

  - `"mid-conversation-output-config-2026-07-01"`

  - `"thinking-binding-controls-2026-08-01"`

  - `"mid-conversation-system-clear-at-2026-08-21"`

  - `"compact-2026-09-04"`

  - `"inline-tools-2026-09-15"`

  - `"mcp-client-2026-09-15"`

  - `"ce-plugins-2026-09-01"`

  - `"spend-limit-reads-2026-09-26"`

  - `"telemetry-destinations-2026-08-11"`

  - `"webhooks-2026-10-07"`

  - `"admin-user-sign-out-2026-10-08"`

  - `"message-threads-2026-08-12"`

  - `"analytics-usage-cost-2026-08-24"`

  - `"experimental-claude-tag-2026-10-21"`

  - `"admin-ip-allowlist-2026-10-22"`

  - `"ce-claude-code-managed-settings-2026-10-06"`

  - `"ce-connectors-2026-09-16"`

  - `"ce-project-tags-2026-10-09"`

  - `"efs-2026-10-01"`

  - `"google-managed-data-controls-2026-09-01"`

  - `"mcp-client-2026-11-21"`

  - `"platform-efs-attestation-2026-11-05"`

  - `"resumption-2026-10-08"`

  - `"thinking-display-titles-2026-12-01"`

  - `"user-profiles-billing-2026-10-01"`

## Returns

- `data: array of BetaClaudeTagSlackWorkspace`

  Workspaces on this page, newest first.

  - `type: "slack_workspace"`

  - `id: string`

    The workspace's identifier. Starts with `slws_`. It does not change for as long as the workspace is set up. A workspace that is removed and set up again has a new one, and the old one keeps returning 404; look the workspace up by its Slack identifier for the new one.

  - `created_at: string`

    Time the workspace was set up, by whichever route. It does not change for as long as `id` does not.

    format: date-time

  - `settings: BetaClaudeTagSettings`

    What the workspace itself stores or, with `include_inherited`, what applies in it. `sources` says which.

    - `enabled: boolean or null`

      Whether Claude is on. The nearest settings level that sets it decides.

    - `environment_id: string or null`

      The environment Claude's sessions run in, starting with `env_`, or the identifier of a self-hosted runner pool, starting with `ccpool_`. The nearest settings level that sets it decides.

    - `guest_policy: BetaClaudeTagGuestPolicy or null`

      What Claude does in a channel while a Slack guest is in it. The nearest settings level that sets it decides.

      - `BetaClaudeTagGuestPolicyAllow object`

        Claude answers in the channel.

        - `type: "allow"`

      - `BetaClaudeTagGuestPolicyRestrict object`

        Claude does not answer in the channel.

        - `type: "restrict"`

      - `BetaClaudeTagGuestPolicyChannelOnly object`

        Claude answers with only the Bundles attached to the channel itself.

        - `type: "channel_only"`

    - `instructions: string or null`

      Instructions for Claude. Instructions add up: the text of every settings level that sets it is joined, broadest first.

    - `model: string or null`

      The model Claude uses: a model identifier or the name of a model line. The nearest settings level that sets it decides. When none does, Claude uses the product's default model.

    - `reply_mode: BetaClaudeTagReplyMode or null`

      How Claude takes part in the channel. Only a channel stores one, and no settings level passes one on, so it is always null on a workspace. Null on a channel means the channel stores none yet: Claude then follows the reply mode chosen in Slack, if one was, else `automatic`. A stored reply mode can be changed but never cleared.

      - `BetaClaudeTagReplyModeAutomatic object`

        Claude reads along and joins in when it can help, and pauses on its own in quiet or busy channels.

        - `type: "automatic"`

      - `BetaClaudeTagReplyModeMentionOnly object`

        Claude replies only when it is @-mentioned.

        - `type: "mention_only"`

      - `BetaClaudeTagReplyModeAlwaysAwake object`

        Like `automatic`, but Claude never pauses on its own. Available where it is enabled for the channel.

        - `type: "always_awake"`

      - `BetaClaudeTagReplyModeThread object`

        Every new top-level message in the channel gets its own reply from Claude, in a thread under it. Available where it is enabled for the channel, and only once Claude has been used in the channel.

        - `type: "thread"`

  - `slack: BetaClaudeTagSlackWorkspaceIdentifiers`

    Slack's own identifier for the workspace.

    - `workspace_id: string`

      Slack's identifier for the workspace, starting with `T`, such as `T0123ABCD`.

  - `sources: BetaClaudeTagSettingSources`

    For each setting, the settings level its value in `settings` comes from.

    - `enabled: BetaClaudeTagSettingSource or null`

      The settings level `enabled` comes from.

      - `BetaClaudeTagSlackChannelSettingSource object`

        The value comes from the addressed Slack channel itself.

        - `type: "slack_channel"`

        - `slack_channel_id: string`

          The channel's identifier, starting with `slch_`.

      - `BetaClaudeTagSlackWorkspaceSettingSource object`

        The value comes from a Slack workspace of the organization.

        - `type: "slack_workspace"`

        - `slack_workspace_id: string`

          The workspace's identifier, starting with `slws_`.

      - `BetaClaudeTagSlackParentChannelSettingSource object`

        The value comes from the channel that a code channel was started from. A parent channel contributes `instructions` and `environment_id` only.

        - `type: "slack_parent_channel"`

        - `slack_channel_id: string`

          The parent channel's identifier, starting with `slch_`.

      - `BetaClaudeTagSlackDefaultSettingSource object`

        The value comes from the organization's Slack defaults, which have no identifier.

        - `type: "slack_default"`

      - `BetaClaudeTagDefaultSettingSource object`

        No settings level sets a value, and the built-in default applies.

        - `type: "default"`

      - `BetaClaudeTagSlackGridChannelSettingSource object`

        The value comes from the addressed channel as it is set up under another workspace of its Enterprise Grid: a channel shared across the Grid keeps one Slack channel identifier in every workspace that sees it.

        - `type: "slack_grid_channel"`

        - `slack: BetaClaudeTagSlackChannelIdentifiers`

          Slack's own identifiers for the channel under that other workspace.

          - `channel_id: string`

            Slack's identifier for the channel, starting with `C` or `G`, such as `C0456EFGH`.

            minLength: 2, maxLength: 32

          - `workspace_id: string`

            Slack's identifier for the workspace the channel is in, starting with `T`, such as `T0123ABCD`.

            minLength: 2, maxLength: 32

    - `environment_id: BetaClaudeTagSettingSource or null`

      The settings level `environment_id` comes from.

    - `guest_policy: BetaClaudeTagSettingSource or null`

      The settings level `guest_policy` comes from.

    - `instructions: array of BetaClaudeTagSettingSource`

      Every settings level that contributes text to `instructions`, broadest first, in the order their text is joined. Empty when none does.

      - `BetaClaudeTagSlackChannelSettingSource object`

        The value comes from the addressed Slack channel itself.

      - `BetaClaudeTagSlackWorkspaceSettingSource object`

        The value comes from a Slack workspace of the organization.

      - `BetaClaudeTagSlackParentChannelSettingSource object`

        The value comes from the channel that a code channel was started from. A parent channel contributes `instructions` and `environment_id` only.

      - `BetaClaudeTagSlackDefaultSettingSource object`

        The value comes from the organization's Slack defaults, which have no identifier.

      - `BetaClaudeTagDefaultSettingSource object`

        No settings level sets a value, and the built-in default applies.

      - `BetaClaudeTagSlackGridChannelSettingSource object`

        The value comes from the addressed channel as it is set up under another workspace of its Enterprise Grid: a channel shared across the Grid keeps one Slack channel identifier in every workspace that sees it.

    - `model: BetaClaudeTagSettingSource or null`

      The settings level `model` comes from.

    - `reply_mode: BetaClaudeTagSettingSource or null`

      The settings level `reply_mode` comes from: the channel when it stores one. With `include_inherited=true` and no stored mode it is `default`.

  - `updated_at: string`

    Time Claude Tag's record of the workspace last changed. It moves on every change to a setting, and can also move when something no response holds changes, so a later value says to read the workspace again, not that a setting changed. Attaching or detaching a Bundle does not by itself move it.

    format: date-time

- `next_page: string or null`

  Cursor for the next page. Null on the last page.

## Errors

Any method can also return the general [HTTP errors](https://platform.claude.com/docs/en/api/errors?sdk=http).

Each code below is the value of `error.details.error_code` in the response body.

- `api_key_scope_missing` (HTTP status 403)

  The API key lacks the scope the request needs: `read:claude_tag` for a read, `write:claude_tag` for a change.

- `claude_tag_writes_not_enabled` (HTTP status 403)

  Changes through the Claude Tag API are not enabled for the organization.

- `compliance_configuration_restricted` (HTTP status 403)

  The organization's compliance configuration does not let Claude Tag store anything new.

- `organization_level_scoped_api_key_required` (HTTP status 403)

  The credential is not a scoped API key that is bound at the organization level.

## Example

```bash
curl https://api.anthropic.com/v1/organizations/claude_tag/slack_workspaces \
    -H 'anthropic-version: 2026-10-21' \
    -H 'anthropic-beta: experimental-claude-tag-2026-10-21' \
    -H "Authorization: Bearer $ANTHROPIC_API_KEY"
```

### Response (200)

```json
{
  "data": [
    {
      "id": "id",
      "created_at": "2019-12-27T18:11:19.117Z",
      "settings": {
        "enabled": true,
        "environment_id": "environment_id",
        "guest_policy": {
          "type": "allow"
        },
        "instructions": "instructions",
        "model": "model",
        "reply_mode": {
          "type": "automatic"
        }
      },
      "slack": {
        "workspace_id": "workspace_id"
      },
      "sources": {
        "enabled": {
          "slack_channel_id": "slack_channel_id",
          "type": "slack_channel"
        },
        "environment_id": {
          "slack_channel_id": "slack_channel_id",
          "type": "slack_channel"
        },
        "guest_policy": {
          "slack_channel_id": "slack_channel_id",
          "type": "slack_channel"
        },
        "instructions": [
          {
            "slack_channel_id": "slack_channel_id",
            "type": "slack_channel"
          }
        ],
        "model": {
          "slack_channel_id": "slack_channel_id",
          "type": "slack_channel"
        },
        "reply_mode": {
          "slack_channel_id": "slack_channel_id",
          "type": "slack_channel"
        }
      },
      "type": "slack_workspace",
      "updated_at": "2019-12-27T18:11:19.117Z"
    }
  ],
  "next_page": "next_page"
}
```