---
title: List Spend Limit Increase Requests
url: https://platform.claude.com/docs/en/api/beta/organization/spend_limits/increase_requests/list
---

# List Spend Limit Increase Requests

**GET** `/v1/organizations/spend_limit_increase_requests`

List spend limit increase requests, most recent first.

Pending requests include a live `spend_summary` for the requester.
Requests whose requester is no longer a member are excluded.

## Query parameters

- `"actor_ids[]": optional array of string`

  Filter by requester, as `user_...` tagged IDs.

- `limit: optional number`

  default: 20, minimum: 1, maximum: 1000

- `page: optional string`

  Opaque cursor from a previous response's `next_page`.

- `"status[]": optional array of BetaSpendLimitIncreaseRequestStatus`

  Filter by status. Omit to return all.

  - `"approved"`

  - `"denied"`

  - `"pending"`

## Headers

- `"anthropic-version": optional string`

  The version of the Claude API you want to use.

  Read more about versioning and our version history [here](https://platform.claude.com/docs/en/api/versioning?sdk=http).

## Returns

- `data: array of BetaSpendLimitIncreaseRequest`

  - `type: "spend_limit_increase_request"`

    default: spend_limit_increase_request

  - `id: string`

  - `actor: BetaSpendLimitIncreaseRequestActor`

    Who submitted the increase request.

    - `BetaSpendLimitUserActor object`

      A user within the organization. `name` and `email_address` are
      null when the underlying account is unavailable or has been deleted;
      `deleted` is true only for deleted accounts.

      - `type: "user_actor"`

        Actor type. Always `user_actor`.

        default: user_actor

      - `deleted: boolean`

        True only when the underlying account has been deleted.

        default: false

      - `email_address: string or null`

        The user's email address. Null when the account is unavailable or has been deleted.

      - `name: string or null`

        The user's current display name. Null when the account is unavailable, has been deleted, or has no name set.

      - `user_id: string`

        Tagged ID of the user.

    - `BetaSpendLimitScopedAPIKeyActor object`

      A scoped Admin API key acting on behalf of the organization.

      - `type: "scoped_api_key_actor"`

        default: scoped_api_key_actor

      - `scoped_api_key_id: string`

  - `created_at: string`

    format: date-time

  - `period: BetaSpendLimitPeriod`

    - `"daily"`

    - `"monthly"`

    - `"weekly"`

  - `resolution: BetaSpendLimitIncreaseRequestResolution or null`

    How the request was resolved, or `null` while it is pending.

    - `BetaSpendLimitIncreaseRequestDecisionResolution object`

      The request was resolved in some way other than automatic approval: an
      approve or deny call to this API, an admin's action in claude.ai, or an
      action by Anthropic.

      - `type: "decision"`

        Always `decision` for this variant.

        default: decision

    - `BetaSpendLimitIncreaseRequestAutoApprovalResolution object`

      The request was approved automatically under the organization's
      auto-approval setting. The member's per-user limit for the request's
      `period` was raised by a fixed amount for the rest of that period. While
      the raise is in place, that limit's `auto_raise` field says when it
      expires.

      - `type: "auto_approval"`

        Always `auto_approval` for this variant.

        default: auto_approval

      - `amount: string`

        The per-user limit the approval set, as a non-negative integer decimal string in the minor unit of `currency`.

      - `currency: string`

        ISO 4217 code of the currency of `amount` and `increase_amount`.

      - `increase_amount: string`

        What the approval added to the limit that stopped the member, as a non-negative integer decimal string in the minor unit of `currency`.

  - `resolved_at: string or null`

    format: date-time

  - `resolved_by: BetaSpendLimitIncreaseRequestResolvedBy or null`

    Who approved or denied the increase request.

    - `BetaSpendLimitUserActor object`

      A user within the organization. `name` and `email_address` are
      null when the underlying account is unavailable or has been deleted;
      `deleted` is true only for deleted accounts.

    - `BetaSpendLimitScopedAPIKeyActor object`

      A scoped Admin API key acting on behalf of the organization.

  - `spend_summary: BetaSpendSummary or null`

    Per-member effective-limit report row (`GET /spend_limits/effective`).

    - `actor: BetaSpendLimitUserActor or BetaSpendLimitScopedAPIKeyActor`

      - `BetaSpendLimitUserActor object`

        A user within the organization. `name` and `email_address` are
        null when the underlying account is unavailable or has been deleted;
        `deleted` is true only for deleted accounts.

      - `BetaSpendLimitScopedAPIKeyActor object`

        A scoped Admin API key acting on behalf of the organization.

    - `amount: string or null`

      Effective limit amount as a non-negative integer decimal string in the minor unit of `currency` (cents for USD). `null` means no limit applies for this row's `period` — each period resolves independently, so another period may still cap this member.

    - `auto_raise: BetaSpendLimitAutoRaise or null`

      The `auto_raise` of the limit that `spend_limit_id` identifies: `null` unless `source` is the member's own per-user limit (type `user`) and that limit has an automatic raise.

      - `expires_at: string`

        RFC 3339 datetime at which the raise expires: the start of the limit's next period. The limit keeps the raised amount until Anthropic reverts it some time later, so this can be in the past.

        format: date-time

      - `reverts_to: BetaSpendLimitAutoRaiseRevertsTo`

        What the revert does: restore the member's earlier per-user amount, or remove this limit so an inherited one applies again.

        - `BetaSpendLimitAutoRaiseRevertsToAmount object`

          The member had a per-user limit before the raise. The revert restores
          this amount.

          - `type: "amount"`

            Always `amount` for this variant.

            default: amount

          - `amount: string`

            The per-user limit the member had before the raise, as a non-negative integer decimal string in the minor unit of the limit's `currency`.

        - `BetaSpendLimitAutoRaiseRevertsToInherited object`

          The member had no per-user limit for this period before the raise. The
          revert removes this limit, and any inherited limit applies again.

          - `type: "inherited"`

            Always `inherited` for this variant.

            default: inherited

      - `spend_limit_increase_request_id: string`

        Tagged ID (`slir_...`) of the spend-limit increase request whose automatic approval set this limit.

    - `currency: string`

      ISO 4217 code of the organization's billing currency; the unit for `amount` and `period_to_date_spend`.

    - `period: BetaSpendLimitPeriod`

      Period this row's effective limit and spend are reported for.

    - `period_to_date_spend: string`

      The member's spend so far in the current period, as a non-negative decimal string in the minor unit of `currency` (cents for USD). May carry fractional minor units up to three decimal places (e.g. `"12050.5"`) — metered usage is not rounded to whole cents. Reads as `"0"` when the spend reading is temporarily unavailable.

    - `scope: BetaSpendLimitUserScope or BetaSpendLimitSeatTierScope or BetaSpendLimitRBACGroupScope or 4 more`

      - `BetaSpendLimitUserScope object`

        Scope selecting a single member of the organization.

        - `type: "user"`

          Scope type. Always `user` for this scope.

          default: user

        - `user_id: string`

          Tagged ID of the member the spend limit applies to.

      - `BetaSpendLimitSeatTierScope object`

        - `type: "seat_tier"`

          default: seat_tier

        - `seat_tier: string`

      - `BetaSpendLimitRBACGroupScope object`

        - `type: "rbac_group"`

          default: rbac_group

        - `rbac_group_id: string`

      - `BetaSpendLimitOrganizationServiceScope object`

        - `type: "organization_service"`

          default: organization_service

        - `service: string`

      - `BetaSpendLimitOrganizationScope object`

        - `type: "organization"`

          default: organization

      - `BetaSpendLimitWorkspaceScope object`

        Scope selecting one workspace of a Claude Console organization.

        - `type: "workspace"`

          Scope type. Always `workspace` for this scope.

          default: workspace

        - `workspace_id: string`

          Tagged ID of the workspace the spend limit applies to.

      - `BetaSpendLimitUsageTierScope object`

        Scope of the monthly spend cap Anthropic sets for a Claude Console
        organization from its usage tier, or a higher cap Anthropic granted the
        organization. Read-only; its `created_at` and `updated_at` are the
        organization's creation time, so `amount` can change while `updated_at` stays
        the same.

        - `type: "usage_tier"`

          Scope type. Always `usage_tier` for this scope.

          default: usage_tier

    - `source: BetaSpendLimitUserScope or BetaSpendLimitSeatTierScope or BetaSpendLimitRBACGroupScope or 4 more`

      - `BetaSpendLimitUserScope object`

        Scope selecting a single member of the organization.

      - `BetaSpendLimitSeatTierScope object`

      - `BetaSpendLimitRBACGroupScope object`

      - `BetaSpendLimitOrganizationServiceScope object`

      - `BetaSpendLimitOrganizationScope object`

      - `BetaSpendLimitWorkspaceScope object`

        Scope selecting one workspace of a Claude Console organization.

      - `BetaSpendLimitUsageTierScope object`

        Scope of the monthly spend cap Anthropic sets for a Claude Console
        organization from its usage tier, or a higher cap Anthropic granted the
        organization. Read-only; its `created_at` and `updated_at` are the
        organization's creation time, so `amount` can change while `updated_at` stays
        the same.

    - `spend_limit_id: string`

  - `status: BetaSpendLimitIncreaseRequestStatus`

    - `"approved"`

    - `"denied"`

    - `"pending"`

- `next_page: string or null`

## Example

```bash
curl https://api.anthropic.com/v1/organizations/spend_limit_increase_requests \
    -H 'anthropic-version: 2026-10-21' \
    -H "Authorization: Bearer $ANTHROPIC_API_KEY"
```

### Response (200)

```json
{
  "data": [
    {
      "id": "id",
      "actor": {
        "deleted": true,
        "email_address": "email_address",
        "name": "name",
        "type": "user_actor",
        "user_id": "user_01WxYzAbCdEfGhJkMnPqRsTu"
      },
      "created_at": "2019-12-27T18:11:19.117Z",
      "period": "daily",
      "resolution": {
        "type": "decision"
      },
      "resolved_at": "2019-12-27T18:11:19.117Z",
      "resolved_by": {
        "deleted": true,
        "email_address": "email_address",
        "name": "name",
        "type": "user_actor",
        "user_id": "user_01WxYzAbCdEfGhJkMnPqRsTu"
      },
      "spend_summary": {
        "actor": {
          "deleted": true,
          "email_address": "email_address",
          "name": "name",
          "type": "user_actor",
          "user_id": "user_01WxYzAbCdEfGhJkMnPqRsTu"
        },
        "amount": "50000",
        "auto_raise": {
          "expires_at": "2019-12-27T18:11:19.117Z",
          "reverts_to": {
            "amount": "50000",
            "type": "amount"
          },
          "spend_limit_increase_request_id": "spend_limit_increase_request_id"
        },
        "currency": "USD",
        "period": "daily",
        "period_to_date_spend": "12050.5",
        "scope": {
          "type": "user",
          "user_id": "user_01WxYzAbCdEfGhJkMnPqRsTu"
        },
        "source": {
          "type": "user",
          "user_id": "user_01WxYzAbCdEfGhJkMnPqRsTu"
        },
        "spend_limit_id": "spend_limit_id"
      },
      "status": "approved",
      "type": "spend_limit_increase_request"
    }
  ],
  "next_page": "next_page"
}
```