---
title: List Spend Limits
url: https://platform.claude.com/docs/en/api/beta/organization/spend_limits/list
---

# List Spend Limits

**GET** `/v1/organizations/spend_limits`

List the organization's spend limits.

A Claude Console organization's limits, including any read-only `usage_tier`
limit, come newest first. Listing them is in an early access preview. To
request access, contact your Anthropic account team. A Claude Enterprise
organization's limits are grouped by scope type, in the order `organization`,
`seat_tier`, `rbac_group`, `organization_service`, `user`; within a type they
come in a fixed order that is not creation order.

## Query parameters

- `limit: optional number`

  Maximum number of limits per page. Defaults to `20`.

  default: 20, minimum: 1, maximum: 1000

- `page: optional string`

  Opaque cursor from a previous response's `next_page` field.

- `"scope_type[]": optional array of "organization" or "organization_service" or "rbac_group" or 4 more`

  Return only limits with these scope types. Omit for all. A scope type that doesn't apply to the organization gets a 400 error.

  maxItems: 100

  - `"organization"`

  - `"organization_service"`

  - `"rbac_group"`

  - `"seat_tier"`

  - `"usage_tier"`

  - `"user"`

  - `"workspace"`

- `workspace_id: optional string`

  Return only the limits whose `scope.workspace_id` is this workspace (`wrkspc_...`). Claude Console organizations only; other organizations get a 400 error.

## Headers

- `"anthropic-version": optional string`

  The version of the Claude API you want to use.

  Read more about versioning and our version history [here](https://platform.claude.com/docs/en/api/versioning?sdk=http).

- `"anthropic-beta": array of AnthropicBeta`

  This endpoint is in beta: requests must send `spend-limit-reads-2026-09-26` in this header.

  - `string`

  - `"computer-use-2024-10-22"`

  - `"computer-use-2025-01-24"`

  - `"output-128k-2025-02-19"`

  - `"mcp-client-2025-04-04"`

  - `"mcp-client-2025-11-20"`

  - `"dev-full-thinking-2025-05-14"`

  - `"interleaved-thinking-2025-05-14"`

  - `"code-execution-2025-05-22"`

  - `"context-1m-2025-08-07"`

  - `"context-management-2025-06-27"`

  - `"model-context-window-exceeded-2025-08-26"`

  - `"fast-mode-2026-02-01"`

  - `"output-300k-2026-03-24"`

  - `"user-profiles-2026-03-24"`

  - `"user-profiles-2026-08-18"`

  - `"user-profiles-2026-09-04"`

  - `"advisor-tool-2026-03-01"`

  - `"managed-agents-2026-04-01"`

  - `"dreaming-2026-04-21"`

  - `"thinking-token-count-2026-05-13"`

  - `"server-side-fallback-2026-06-01"`

  - `"server-side-fallback-2026-07-01"`

  - `"fallback-credit-2026-06-01"`

  - `"fallback-credit-2026-07-01"`

  - `"agent-memory-2026-07-22"`

  - `"mid-conversation-tool-changes-2026-07-01"`

  - `"compact-2026-01-12"`

  - `"computer-use-2025-11-24"`

  - `"mcp-tunnels-2026-06-22"`

  - `"structured-outputs-2025-11-13"`

  - `"task-budgets-2026-03-13"`

  - `"thinking-display-updates-2026-08-18"`

  - `"mid-conversation-output-config-2026-07-01"`

  - `"thinking-binding-controls-2026-08-01"`

  - `"mid-conversation-system-clear-at-2026-08-21"`

  - `"compact-2026-09-04"`

  - `"inline-tools-2026-09-15"`

  - `"mcp-client-2026-09-15"`

  - `"ce-plugins-2026-09-01"`

  - `"spend-limit-reads-2026-09-26"`

  - `"telemetry-destinations-2026-08-11"`

  - `"webhooks-2026-10-07"`

  - `"admin-user-sign-out-2026-10-08"`

  - `"message-threads-2026-08-12"`

  - `"analytics-usage-cost-2026-08-24"`

  - `"experimental-claude-tag-2026-10-21"`

  - `"admin-ip-allowlist-2026-10-22"`

  - `"ce-claude-code-managed-settings-2026-10-06"`

  - `"ce-connectors-2026-09-16"`

  - `"ce-project-tags-2026-10-09"`

  - `"efs-2026-10-01"`

  - `"google-managed-data-controls-2026-09-01"`

  - `"mcp-client-2026-11-21"`

  - `"platform-efs-attestation-2026-11-05"`

  - `"resumption-2026-10-08"`

  - `"thinking-display-titles-2026-12-01"`

  - `"user-profiles-billing-2026-10-01"`

## Returns

- `data: array of BetaSpendLimit`

  - `type: "spend_limit"`

    Object type. Always `spend_limit`.

    default: spend_limit

  - `id: string`

    Unique tagged ID of the spend limit (`spl_...`).

  - `amount: string or null`

    Limit amount as a non-negative integer decimal string in the minor unit of `currency` (cents for USD): "50000" is $500.00. `null` means no numeric cap is configured at this scope — see the effective report for whether a limit applies.

  - `auto_raise: BetaSpendLimitAutoRaise or null`

    Read-only. The automatic raise on this limit, or `null` if it has none. Only a Claude Enterprise member's per-user limit can have one. The raise is set when the member's spend-limit increase request is approved automatically, and Anthropic reverts the limit some time after the raise's `expires_at`. Setting the limit to a different amount before the revert, through this API or in claude.ai, ends the raise for good: this field becomes `null` and the limit is not reverted, even if a later write sets the raised amount again. Setting the same amount leaves the raise in place, and the limit still reverts. A later period's automatic approval can start a new raise on the same limit.

    - `expires_at: string`

      RFC 3339 datetime at which the raise expires: the start of the limit's next period. The limit keeps the raised amount until Anthropic reverts it some time later, so this can be in the past.

      format: date-time

    - `reverts_to: BetaSpendLimitAutoRaiseRevertsTo`

      What the revert does: restore the member's earlier per-user amount, or remove this limit so an inherited one applies again.

      - `BetaSpendLimitAutoRaiseRevertsToAmount object`

        The member had a per-user limit before the raise. The revert restores
        this amount.

        - `type: "amount"`

          Always `amount` for this variant.

          default: amount

        - `amount: string`

          The per-user limit the member had before the raise, as a non-negative integer decimal string in the minor unit of the limit's `currency`.

      - `BetaSpendLimitAutoRaiseRevertsToInherited object`

        The member had no per-user limit for this period before the raise. The
        revert removes this limit, and any inherited limit applies again.

        - `type: "inherited"`

          Always `inherited` for this variant.

          default: inherited

    - `spend_limit_increase_request_id: string`

      Tagged ID (`slir_...`) of the spend-limit increase request whose automatic approval set this limit.

  - `created_at: string`

    RFC 3339 datetime at which the spend limit was created.

    format: date-time

  - `currency: string`

    ISO 4217 code of the organization's billing currency; the unit for `amount`.

  - `is_enabled: boolean`

    Read-only. `false` when extra usage is switched off for this organization (`organization` limit); `amount` is kept and applies again when it's switched back on. Always `true` for other limits.

  - `period: BetaSpendLimitPeriod`

    Length of the window the limit resets over. `amount` caps spend within each period.

    - `"daily"`

    - `"monthly"`

    - `"weekly"`

  - `scope: BetaSpendLimitUserScope or BetaSpendLimitSeatTierScope or BetaSpendLimitRBACGroupScope or 4 more`

    What the limit applies to. A tagged union on `type`; each variant carries the identifier for its scope.

    - `BetaSpendLimitUserScope object`

      Scope selecting a single member of the organization.

      - `type: "user"`

        Scope type. Always `user` for this scope.

        default: user

      - `user_id: string`

        Tagged ID of the member the spend limit applies to.

    - `BetaSpendLimitSeatTierScope object`

      - `type: "seat_tier"`

        default: seat_tier

      - `seat_tier: string`

    - `BetaSpendLimitRBACGroupScope object`

      - `type: "rbac_group"`

        default: rbac_group

      - `rbac_group_id: string`

    - `BetaSpendLimitOrganizationServiceScope object`

      - `type: "organization_service"`

        default: organization_service

      - `service: string`

    - `BetaSpendLimitOrganizationScope object`

      - `type: "organization"`

        default: organization

    - `BetaSpendLimitWorkspaceScope object`

      Scope selecting one workspace of a Claude Console organization.

      - `type: "workspace"`

        Scope type. Always `workspace` for this scope.

        default: workspace

      - `workspace_id: string`

        Tagged ID of the workspace the spend limit applies to.

    - `BetaSpendLimitUsageTierScope object`

      Scope of the monthly spend cap Anthropic sets for a Claude Console
      organization from its usage tier, or a higher cap Anthropic granted the
      organization. Read-only; its `created_at` and `updated_at` are the
      organization's creation time, so `amount` can change while `updated_at` stays
      the same.

      - `type: "usage_tier"`

        Scope type. Always `usage_tier` for this scope.

        default: usage_tier

  - `updated_at: string`

    RFC 3339 datetime at which the spend limit was last modified.

    format: date-time

- `next_page: string or null`

## Errors

Any method can also return the general [HTTP errors](https://platform.claude.com/docs/en/api/errors?sdk=http).

Each code below is the value of `error.details.error_code` in the response body.

- `organization_type_not_supported` (HTTP status 400)

  The endpoint does not support the organization's type. Each endpoint's description says which organization types it supports.

## Example

```bash
curl https://api.anthropic.com/v1/organizations/spend_limits \
    -H 'anthropic-version: 2026-10-21' \
    -H 'anthropic-beta: spend-limit-reads-2026-09-26' \
    -H "Authorization: Bearer $ANTHROPIC_API_KEY"
```

### Response (200)

```json
{
  "data": [
    {
      "id": "id",
      "amount": "50000",
      "auto_raise": {
        "expires_at": "2019-12-27T18:11:19.117Z",
        "reverts_to": {
          "amount": "50000",
          "type": "amount"
        },
        "spend_limit_increase_request_id": "spend_limit_increase_request_id"
      },
      "created_at": "2019-12-27T18:11:19.117Z",
      "currency": "USD",
      "is_enabled": true,
      "period": "daily",
      "scope": {
        "type": "user",
        "user_id": "user_01WxYzAbCdEfGhJkMnPqRsTu"
      },
      "type": "spend_limit",
      "updated_at": "2019-12-27T18:11:19.117Z"
    }
  ],
  "next_page": "next_page"
}
```