---
title: List Telemetry Destination Workspaces
url: https://platform.claude.com/docs/en/api/beta/organization/telemetry_destinations/workspaces/list
---

# List Telemetry Destination Workspaces

**GET** `/v1/organizations/telemetry_destinations/{destination_id}/workspaces`

List the workspaces on a destination's workspace list, newest entry first.

A destination whose `workspaces.type` is `all` doesn't have a list, so its page is empty. The list includes archived workspaces.

See the [OpenTelemetry export guide](https://platform.claude.com/docs/en/manage-claude/opentelemetry/api?sdk=http#choose-workspaces-for-a-destination) to learn more about choosing the workspaces of a destination.

## Path parameters

- `destination_id: string`

  ID of the destination (`tdst_...`).

## Query parameters

- `limit: optional number`

  Number of entries to return per page, between 1 and 1,000. Defaults to 20.

  format: int32

- `page: optional string`

  Opaque cursor from a previous response's `next_page`. Leave it out to get the first page.

## Headers

- `"anthropic-version": optional string`

  The version of the Claude API you want to use.

  Read more about versioning and our version history [here](https://platform.claude.com/docs/en/api/versioning?sdk=http).

- `"anthropic-beta": optional array of AnthropicBeta`

  Optional header to specify the beta version(s) you want to use.

  - `string`

  - `"computer-use-2024-10-22"`

  - `"computer-use-2025-01-24"`

  - `"output-128k-2025-02-19"`

  - `"mcp-client-2025-04-04"`

  - `"mcp-client-2025-11-20"`

  - `"dev-full-thinking-2025-05-14"`

  - `"interleaved-thinking-2025-05-14"`

  - `"code-execution-2025-05-22"`

  - `"context-1m-2025-08-07"`

  - `"context-management-2025-06-27"`

  - `"model-context-window-exceeded-2025-08-26"`

  - `"fast-mode-2026-02-01"`

  - `"output-300k-2026-03-24"`

  - `"user-profiles-2026-03-24"`

  - `"user-profiles-2026-08-18"`

  - `"user-profiles-2026-09-04"`

  - `"advisor-tool-2026-03-01"`

  - `"managed-agents-2026-04-01"`

  - `"dreaming-2026-04-21"`

  - `"thinking-token-count-2026-05-13"`

  - `"server-side-fallback-2026-06-01"`

  - `"server-side-fallback-2026-07-01"`

  - `"fallback-credit-2026-06-01"`

  - `"fallback-credit-2026-07-01"`

  - `"agent-memory-2026-07-22"`

  - `"mid-conversation-tool-changes-2026-07-01"`

  - `"compact-2026-01-12"`

  - `"computer-use-2025-11-24"`

  - `"mcp-tunnels-2026-06-22"`

  - `"structured-outputs-2025-11-13"`

  - `"task-budgets-2026-03-13"`

  - `"thinking-display-updates-2026-08-18"`

  - `"mid-conversation-output-config-2026-07-01"`

  - `"thinking-binding-controls-2026-08-01"`

  - `"mid-conversation-system-clear-at-2026-08-21"`

  - `"compact-2026-09-04"`

  - `"inline-tools-2026-09-15"`

  - `"mcp-client-2026-09-15"`

  - `"ce-plugins-2026-09-01"`

  - `"spend-limit-reads-2026-09-26"`

  - `"telemetry-destinations-2026-08-11"`

  - `"webhooks-2026-10-07"`

  - `"admin-user-sign-out-2026-10-08"`

  - `"message-threads-2026-08-12"`

  - `"analytics-usage-cost-2026-08-24"`

  - `"experimental-claude-tag-2026-10-21"`

  - `"admin-ip-allowlist-2026-10-22"`

  - `"ce-claude-code-managed-settings-2026-10-06"`

  - `"ce-connectors-2026-09-16"`

  - `"ce-project-tags-2026-10-09"`

  - `"efs-2026-10-01"`

  - `"google-managed-data-controls-2026-09-01"`

  - `"mcp-client-2026-11-21"`

  - `"platform-efs-attestation-2026-11-05"`

  - `"resumption-2026-10-08"`

  - `"thinking-display-titles-2026-12-01"`

  - `"user-profiles-billing-2026-10-01"`

## Returns

- `data: array of BetaTelemetryDestinationWorkspace`

  Entries on this page, newest first.

  - `type: "telemetry_destination_workspace"`

  - `created_at: string`

    Time the workspace was added to the list.

    format: date-time

  - `telemetry_destination_id: string`

    ID of the telemetry destination (`tdst_...`).

  - `workspace_id: string`

    ID of the workspace (`wrkspc_...`).

- `next_page: string or null`

  Cursor for the next page. Null on the last page.

## Example

```bash
curl https://api.anthropic.com/v1/organizations/telemetry_destinations/$DESTINATION_ID/workspaces \
    -H 'anthropic-version: 2026-10-21' \
    -H "Authorization: Bearer $ANTHROPIC_API_KEY"
```

### Response (200)

```json
{
  "data": [
    {
      "created_at": "2019-12-27T18:11:19.117Z",
      "telemetry_destination_id": "telemetry_destination_id",
      "type": "telemetry_destination_workspace",
      "workspace_id": "workspace_id"
    }
  ],
  "next_page": "next_page"
}
```

## Example (Claude Platform on AWS)

```bash
curl https://aws-external-anthropic.$AWS_REGION.api.aws/v1/organizations/telemetry_destinations/$DESTINATION_ID/workspaces \
    -H 'anthropic-version: 2026-10-21' \
    --aws-sigv4 "aws:amz:$AWS_REGION:aws-external-anthropic" \
    --user "$AWS_ACCESS_KEY_ID:$AWS_SECRET_ACCESS_KEY" \
    -H "x-amz-security-token: $AWS_SESSION_TOKEN" \
    -H "anthropic-workspace-id: $ANTHROPIC_AWS_WORKSPACE_ID"
```

## Example (Google Cloud, Anthropic managed)

```bash
curl https://claude.googleapis.com/v1/projects/$ANTHROPIC_GOOGLE_CLOUD_PROJECT/locations/global/claudeOrganization/invoke/v1/organizations/telemetry_destinations/$DESTINATION_ID/workspaces \
    -H 'anthropic-version: 2026-10-21' \
    -H "Authorization: Bearer $(gcloud auth application-default print-access-token)"
```