---
title: List Telemetry Destinations
url: https://platform.claude.com/docs/en/api/beta/organization/telemetry_destinations/list
---

# List Telemetry Destinations

**GET** `/v1/organizations/telemetry_destinations`

List the organization's destinations, newest first, optionally only those that cover given workspaces.

See the [OpenTelemetry export guide](https://platform.claude.com/docs/en/manage-claude/opentelemetry/api?sdk=http) to learn more about destinations.

## Query parameters

- `limit: optional number`

  Number of destinations to return per page, between 1 and 1,000. Defaults to 20.

  format: int32

- `page: optional string`

  Opaque cursor from a previous response's `next_page`. Leave it out to get the first page.

- `"workspace_ids[]": optional array of string`

  Return only the destinations that cover at least one of these workspaces (`wrkspc_...`).

  Send at most 100 IDs, as `workspace_ids[]`. A destination covers a workspace when its `workspaces.type` is `all`, when its `include` list has the workspace, or when its `exclude` list doesn't have it. Destinations in either state can match. An ID that isn't the ID of one of the organization's workspaces doesn't match any destination, not even one whose type is `all`.

## Headers

- `"anthropic-version": optional string`

  The version of the Claude API you want to use.

  Read more about versioning and our version history [here](https://platform.claude.com/docs/en/api/versioning?sdk=http).

- `"anthropic-beta": optional array of AnthropicBeta`

  Optional header to specify the beta version(s) you want to use.

  - `string`

  - `"computer-use-2024-10-22"`

  - `"computer-use-2025-01-24"`

  - `"output-128k-2025-02-19"`

  - `"mcp-client-2025-04-04"`

  - `"mcp-client-2025-11-20"`

  - `"dev-full-thinking-2025-05-14"`

  - `"interleaved-thinking-2025-05-14"`

  - `"code-execution-2025-05-22"`

  - `"context-1m-2025-08-07"`

  - `"context-management-2025-06-27"`

  - `"model-context-window-exceeded-2025-08-26"`

  - `"fast-mode-2026-02-01"`

  - `"output-300k-2026-03-24"`

  - `"user-profiles-2026-03-24"`

  - `"user-profiles-2026-08-18"`

  - `"user-profiles-2026-09-04"`

  - `"advisor-tool-2026-03-01"`

  - `"managed-agents-2026-04-01"`

  - `"dreaming-2026-04-21"`

  - `"thinking-token-count-2026-05-13"`

  - `"server-side-fallback-2026-06-01"`

  - `"server-side-fallback-2026-07-01"`

  - `"fallback-credit-2026-06-01"`

  - `"fallback-credit-2026-07-01"`

  - `"agent-memory-2026-07-22"`

  - `"mid-conversation-tool-changes-2026-07-01"`

  - `"compact-2026-01-12"`

  - `"computer-use-2025-11-24"`

  - `"mcp-tunnels-2026-06-22"`

  - `"structured-outputs-2025-11-13"`

  - `"task-budgets-2026-03-13"`

  - `"thinking-display-updates-2026-08-18"`

  - `"mid-conversation-output-config-2026-07-01"`

  - `"thinking-binding-controls-2026-08-01"`

  - `"mid-conversation-system-clear-at-2026-08-21"`

  - `"compact-2026-09-04"`

  - `"inline-tools-2026-09-15"`

  - `"mcp-client-2026-09-15"`

  - `"ce-plugins-2026-09-01"`

  - `"spend-limit-reads-2026-09-26"`

  - `"telemetry-destinations-2026-08-11"`

  - `"webhooks-2026-10-07"`

  - `"admin-user-sign-out-2026-10-08"`

  - `"message-threads-2026-08-12"`

  - `"analytics-usage-cost-2026-08-24"`

  - `"experimental-claude-tag-2026-10-21"`

  - `"admin-ip-allowlist-2026-10-22"`

  - `"ce-claude-code-managed-settings-2026-10-06"`

  - `"ce-connectors-2026-09-16"`

  - `"ce-project-tags-2026-10-09"`

  - `"efs-2026-10-01"`

  - `"google-managed-data-controls-2026-09-01"`

  - `"mcp-client-2026-11-21"`

  - `"platform-efs-attestation-2026-11-05"`

  - `"resumption-2026-10-08"`

  - `"thinking-display-titles-2026-12-01"`

  - `"user-profiles-billing-2026-10-01"`

## Returns

- `data: array of BetaTelemetryDestination`

  Destinations on this page, newest first.

  - `type: "telemetry_destination"`

  - `id: string`

    The unique ID of the destination (`tdst_...`).

  - `created_at: string`

    Time the destination was created.

    format: date-time

  - `delivery_health: BetaTelemetryDestinationDeliveryHealth`

    The most recent delivery results for this destination.

    - `traces: BetaTelemetryDestinationSignalDeliveryHealth`

      The most recent results of the deliveries of spans to this destination.

      - `last_error: string or null`

        A message that describes the most recent failed delivery to the destination, or `null` if no delivery has failed yet.

        Examples are `temporary DNS failure`, `TLS failure`, `timeout`, `connection failure`, `invalid address`, `HTTP error (status 503)`, and `redirect (status 301)`. The message is `invalid address` both for a hostname that doesn't exist and for an address that isn't publicly routable. It never contains the endpoint's response body, a header value, a network address, or TLS details.

        `last_error` and `last_error_at` always change together. A later successful delivery doesn't clear them. If `last_success_at` is later than `last_error_at`, a delivery has succeeded since this failure.

        See the [OpenTelemetry export guide](https://platform.claude.com/docs/en/manage-claude/opentelemetry/api?sdk=http#delivery-errors) to learn the likely cause of each error.

      - `last_error_at: string or null`

        Time of the failure that `last_error` describes. Changes together with `last_error`. Null until a delivery first fails.

        format: date-time

      - `last_success_at: string or null`

        Time of the most recent successful delivery to the destination, or `null` if no delivery has succeeded yet.

        format: date-time

  - `display_name: string or null`

    Human-readable name for the destination. Null when none was set.

  - `endpoint_url: string`

    The base URL of the destination's OTLP/HTTP endpoint, exactly as registered.

    The API appends the per-signal path, such as `/v1/traces`, on delivery, unless `traces.endpoint_url` is set.

  - `header_names: array of string`

    Names of the registered request headers. Header values are write-only and are never returned.

  - `state: BetaTelemetryDestinationState`

    Whether the destination receives deliveries.

    - `BetaTelemetryDestinationStateEnabled object`

      The telemetry destination receives the spans of the workspaces that it covers.

      - `type: "enabled"`

    - `BetaTelemetryDestinationStateDisabled object`

      The API doesn't deliver anything to the telemetry destination.

      Spans produced while it is disabled aren't delivered later.

      - `type: "disabled"`

      - `reason: BetaTelemetryDestinationDisabledReason`

        Whether a caller or the API disabled the destination and, when the API did, why. Read-only.

        - `BetaTelemetryDestinationDisabledReasonCaller object`

          A caller disabled the destination with an update that set `state` to `disabled`.

          - `type: "caller"`

        - `BetaTelemetryDestinationDisabledReasonSustainedFailure object`

          The API disabled the destination because deliveries to it failed, with no successful delivery in between, for longer than a threshold that Anthropic configures and that is not part of this contract. The reason is `invalid_address` instead when the most recent failed delivery failed with an invalid address.

          - `type: "sustained_failure"`

        - `BetaTelemetryDestinationDisabledReasonInvalidAddress object`

          The API disabled the destination because deliveries to it failed for longer than the same threshold as for `sustained_failure`, and the most recent failed delivery failed with an invalid address: the DNS answer says that the endpoint's hostname doesn't exist or doesn't have an address, or the address that the API would connect to isn't publicly routable or is reserved, for example a loopback, link-local, private-network, or cloud-metadata address. The API doesn't connect to such an address, and retries the delivery a bounded number of times as it does after a timeout. A timeout or a server failure of the DNS lookup is a temporary DNS failure instead, not an invalid address.

          - `type: "invalid_address"`

        - `BetaTelemetryDestinationDisabledReasonRedirect object`

          The API disabled the destination because the endpoint answered a delivery with a 3xx status. Redirects are never followed, and one such answer disables the destination at once.

          - `type: "redirect"`

  - `traces: BetaTelemetryDestinationTraces`

    The destination's settings for the traces it receives.

    - `content_mode: BetaTelemetryDestinationContentMode`

      What the exported spans contain.

      - `"metadata_only"`

        The spans contain identifiers, timing, status, token counts, and similar metadata. They don't contain prompt text, completion text, or tool inputs and outputs.

      - `"content"`

        The spans contain the same metadata as `metadata_only`, plus message and tool content.

        An organization with a data-handling restriction, such as under HIPAA, can't choose this mode. The API exports only metadata for such an organization, even to a destination that already has `content`.

    - `enabled: boolean`

      Whether the destination receives traces. A destination whose `enabled` is false keeps its other settings.

    - `endpoint_url: string or null`

      The full URL that the API posts traces to, exactly as registered, or `null` if the destination doesn't have one.

      When it is `null`, the API posts traces to the destination's `endpoint_url` with `/v1/traces` appended.

    - `max_content_bytes: number or null`

      The most bytes of content that one exported span can contain, or `null` if only the API's maximum applies.

      Content means model prompts and responses, and tool inputs and outputs. The API shortens longer content to this size before it delivers the span. A destination whose `content_mode` is `metadata_only` keeps this value. It applies once `content_mode` is `content`.

      format: int32

  - `updated_at: string`

    Time of the last change to the destination's configuration or state. Changes to `delivery_health` don't change it.

    An update that sets a header value always changes it, even when the value is the same as before. Adding or removing a single workspace on the destination's list doesn't change it. An update that changes the list does.

    format: date-time

  - `workspaces: BetaTelemetryDestinationWorkspaces`

    Which of the organization's workspaces the destination covers.

    - `BetaTelemetryDestinationWorkspacesAll object`

      The destination covers every workspace of the organization, including the default workspace, archived workspaces, and workspaces created later. It doesn't have a list.

      - `type: "all"`

    - `BetaTelemetryDestinationWorkspacesInclude object`

      The destination covers the workspaces on its list, and no others.

      - `type: "include"`

    - `BetaTelemetryDestinationWorkspacesExclude object`

      The destination covers every workspace of the organization except the workspaces on its list. A workspace created later is covered until it is added to the list.

      - `type: "exclude"`

- `next_page: string or null`

  Cursor for the next page. Null on the last page.

## Example

```bash
curl https://api.anthropic.com/v1/organizations/telemetry_destinations \
    -H 'anthropic-version: 2026-10-21' \
    -H "Authorization: Bearer $ANTHROPIC_API_KEY"
```

### Response (200)

```json
{
  "data": [
    {
      "id": "id",
      "created_at": "2019-12-27T18:11:19.117Z",
      "delivery_health": {
        "traces": {
          "last_error": "last_error",
          "last_error_at": "2019-12-27T18:11:19.117Z",
          "last_success_at": "2019-12-27T18:11:19.117Z"
        }
      },
      "display_name": "display_name",
      "endpoint_url": "endpoint_url",
      "header_names": [
        "string"
      ],
      "state": {
        "type": "enabled"
      },
      "traces": {
        "content_mode": "metadata_only",
        "enabled": true,
        "endpoint_url": "endpoint_url",
        "max_content_bytes": 0
      },
      "type": "telemetry_destination",
      "updated_at": "2019-12-27T18:11:19.117Z",
      "workspaces": {
        "type": "all"
      }
    }
  ],
  "next_page": "next_page"
}
```

## Example (Claude Platform on AWS)

```bash
curl https://aws-external-anthropic.$AWS_REGION.api.aws/v1/organizations/telemetry_destinations \
    -H 'anthropic-version: 2026-10-21' \
    --aws-sigv4 "aws:amz:$AWS_REGION:aws-external-anthropic" \
    --user "$AWS_ACCESS_KEY_ID:$AWS_SECRET_ACCESS_KEY" \
    -H "x-amz-security-token: $AWS_SESSION_TOKEN" \
    -H "anthropic-workspace-id: $ANTHROPIC_AWS_WORKSPACE_ID"
```

## Example (Google Cloud, Anthropic managed)

```bash
curl https://claude.googleapis.com/v1/projects/$ANTHROPIC_GOOGLE_CLOUD_PROJECT/locations/global/claudeOrganization/invoke/v1/organizations/telemetry_destinations \
    -H 'anthropic-version: 2026-10-21' \
    -H "Authorization: Bearer $(gcloud auth application-default print-access-token)"
```