---
title: List Tunnel Certificates
url: https://platform.claude.com/docs/en/api/beta/tunnels/certificates/list
---

# List Tunnel Certificates

**GET** `/v1/tunnels/{tunnel_id}/certificates`

The Tunnels API is in research preview. It requires the `anthropic-beta: mcp-tunnels-2026-06-22` header and may change without a deprecation period. It supersedes the Admin API endpoints at `/v1/organizations/tunnels`, which remain available during a migration window.

Lists the certificates registered on a tunnel. Archived certificates are excluded unless include_archived is set.

## Path parameters

- `tunnel_id: string`

  ID of the tunnel (`tnl_...`).

## Query parameters

- `include_archived: optional boolean`

  Whether to include archived certificates in the results. Defaults to false.

- `limit: optional number`

  Maximum number of certificates to return per page. Defaults to 20, maximum 1000.

  format: int32, maximum: 1000

- `page: optional string`

  Opaque pagination cursor from a previous `list_tunnel_certificates` response.

## Headers

- `"anthropic-version": optional string`

  The version of the Claude API you want to use.

  Read more about versioning and our version history [here](https://platform.claude.com/docs/en/api/versioning?sdk=http).

- `"anthropic-beta": optional array of AnthropicBeta`

  This endpoint is in beta: requests must send `mcp-tunnels-2026-06-22` in this header.

  - `string`

  - `"computer-use-2024-10-22"`

  - `"computer-use-2025-01-24"`

  - `"output-128k-2025-02-19"`

  - `"mcp-client-2025-04-04"`

  - `"mcp-client-2025-11-20"`

  - `"dev-full-thinking-2025-05-14"`

  - `"interleaved-thinking-2025-05-14"`

  - `"code-execution-2025-05-22"`

  - `"context-1m-2025-08-07"`

  - `"context-management-2025-06-27"`

  - `"model-context-window-exceeded-2025-08-26"`

  - `"fast-mode-2026-02-01"`

  - `"output-300k-2026-03-24"`

  - `"user-profiles-2026-03-24"`

  - `"user-profiles-2026-08-18"`

  - `"user-profiles-2026-09-04"`

  - `"advisor-tool-2026-03-01"`

  - `"managed-agents-2026-04-01"`

  - `"dreaming-2026-04-21"`

  - `"thinking-token-count-2026-05-13"`

  - `"server-side-fallback-2026-06-01"`

  - `"server-side-fallback-2026-07-01"`

  - `"fallback-credit-2026-06-01"`

  - `"fallback-credit-2026-07-01"`

  - `"agent-memory-2026-07-22"`

  - `"mid-conversation-tool-changes-2026-07-01"`

  - `"compact-2026-01-12"`

  - `"computer-use-2025-11-24"`

  - `"mcp-tunnels-2026-06-22"`

  - `"structured-outputs-2025-11-13"`

  - `"task-budgets-2026-03-13"`

  - `"thinking-display-updates-2026-08-18"`

  - `"mid-conversation-output-config-2026-07-01"`

  - `"thinking-binding-controls-2026-08-01"`

  - `"mid-conversation-system-clear-at-2026-08-21"`

  - `"compact-2026-09-04"`

  - `"inline-tools-2026-09-15"`

  - `"mcp-client-2026-09-15"`

  - `"ce-plugins-2026-09-01"`

  - `"spend-limit-reads-2026-09-26"`

  - `"telemetry-destinations-2026-08-11"`

  - `"webhooks-2026-10-07"`

  - `"admin-user-sign-out-2026-10-08"`

  - `"message-threads-2026-08-12"`

  - `"analytics-usage-cost-2026-08-24"`

  - `"experimental-claude-tag-2026-10-21"`

  - `"admin-ip-allowlist-2026-10-22"`

  - `"ce-claude-code-managed-settings-2026-10-06"`

  - `"ce-connectors-2026-09-16"`

  - `"ce-project-tags-2026-10-09"`

  - `"efs-2026-10-01"`

  - `"google-managed-data-controls-2026-09-01"`

  - `"mcp-client-2026-11-21"`

  - `"platform-efs-attestation-2026-11-05"`

  - `"resumption-2026-10-08"`

  - `"thinking-display-titles-2026-12-01"`

  - `"user-profiles-billing-2026-10-01"`

- `"anthropic-workspace-id": optional string`

  Optional header to select the Workspace for this request. The value is a Workspace ID (for example, `wrkspc_011CZkZaBF1tNoB5wlCeusgy`).

  Only needed for credentials that can act on more than one Workspace. A credential that belongs to a specific Workspace may omit it; if sent, it must match that Workspace.

## Returns

- `data: array of BetaTunnelCertificate`

  List of certificates, ordered by created_at descending.

  - `type: "tunnel_certificate"`

  - `id: string`

    Unique identifier for the certificate, prefixed with `tcrt_`.

  - `archived_at: string or null`

    RFC 3339 datetime string indicating when the certificate was archived. Null if it is still in the trusted set.

    format: date-time

  - `created_at: string`

    RFC 3339 datetime string indicating when the certificate was registered.

    format: date-time

  - `expires_at: string or null`

    RFC 3339 datetime string indicating when the certificate expires, or `null` if it does not expire.

    format: date-time

  - `fingerprint: string`

    Lowercase hex SHA-256 fingerprint of the certificate's DER encoding.

  - `tunnel_id: string`

    ID of the tunnel the certificate is registered against.

- `next_page: string or null`

  Pagination cursor for the next page, or null if no more results.

## Example

```bash
curl https://api.anthropic.com/v1/tunnels/$TUNNEL_ID/certificates \
    -H 'anthropic-version: 2026-10-21' \
    -H 'anthropic-beta: mcp-tunnels-2026-06-22' \
    -H "Authorization: Bearer $ANTHROPIC_API_KEY"
```

### Response (200)

```json
{
  "data": [
    {
      "id": "id",
      "archived_at": "2019-12-27T18:11:19.117Z",
      "created_at": "2019-12-27T18:11:19.117Z",
      "expires_at": "2019-12-27T18:11:19.117Z",
      "fingerprint": "fingerprint",
      "tunnel_id": "tunnel_id",
      "type": "tunnel_certificate"
    }
  ],
  "next_page": "next_page"
}
```