---
title: List Tunnel Certificates
url: https://platform.claude.com/docs/en/api/beta/organization/mcp_tunnels/tunnel_certificates/list
---

# List Tunnel Certificates

**GET** `/v1/organizations/tunnels/{tunnel_id}/certificates`

**Deprecated**

**Deprecated.** This Admin API endpoint is superseded by `/v1/tunnels` on the Claude API and will be removed after a migration window. New integrations should use [`/v1/tunnels`](https://platform.claude.com/docs/en/api/beta/tunnels?sdk=http) with the `anthropic-beta: mcp-tunnels-2026-06-22` header and a WIF token carrying the `workspace:manage_tunnels` scope. Existing integrations continue to work with the `mcp-tunnels-2026-05-19` header and `org:manage_tunnels` scope during the migration window.

List the certificates registered on a tunnel.

Archived certificates are excluded unless `include_archived` is set.

## Path parameters

- `tunnel_id: string`

  ID of the Tunnel.

## Query parameters

- `include_archived: optional boolean`

  Include archived certificates in the results. Archived certificates are
  excluded by default.

  default: false

- `limit: optional number`

  Maximum number of certificates to return.

  default: 20, minimum: 1, maximum: 1000

- `page: optional string`

  A tunnel has at most two active certificates, so this list is not
  paginated.

## Headers

- `"anthropic-version": optional string`

  The version of the Claude API you want to use.

  Read more about versioning and our version history [here](https://platform.claude.com/docs/en/api/versioning?sdk=http).

- `"anthropic-beta": array of AnthropicBeta`

  This endpoint is in beta: requests must send `mcp-tunnels-2026-05-19` in this header.

  - `string`

  - `"computer-use-2024-10-22"`

  - `"computer-use-2025-01-24"`

  - `"output-128k-2025-02-19"`

  - `"mcp-client-2025-04-04"`

  - `"mcp-client-2025-11-20"`

  - `"dev-full-thinking-2025-05-14"`

  - `"interleaved-thinking-2025-05-14"`

  - `"code-execution-2025-05-22"`

  - `"context-1m-2025-08-07"`

  - `"context-management-2025-06-27"`

  - `"model-context-window-exceeded-2025-08-26"`

  - `"fast-mode-2026-02-01"`

  - `"output-300k-2026-03-24"`

  - `"user-profiles-2026-03-24"`

  - `"user-profiles-2026-08-18"`

  - `"user-profiles-2026-09-04"`

  - `"advisor-tool-2026-03-01"`

  - `"managed-agents-2026-04-01"`

  - `"dreaming-2026-04-21"`

  - `"thinking-token-count-2026-05-13"`

  - `"server-side-fallback-2026-06-01"`

  - `"server-side-fallback-2026-07-01"`

  - `"fallback-credit-2026-06-01"`

  - `"fallback-credit-2026-07-01"`

  - `"agent-memory-2026-07-22"`

  - `"mid-conversation-tool-changes-2026-07-01"`

  - `"compact-2026-01-12"`

  - `"computer-use-2025-11-24"`

  - `"mcp-tunnels-2026-06-22"`

  - `"structured-outputs-2025-11-13"`

  - `"task-budgets-2026-03-13"`

  - `"thinking-display-updates-2026-08-18"`

  - `"mid-conversation-output-config-2026-07-01"`

  - `"thinking-binding-controls-2026-08-01"`

  - `"mid-conversation-system-clear-at-2026-08-21"`

  - `"compact-2026-09-04"`

  - `"inline-tools-2026-09-15"`

  - `"mcp-client-2026-09-15"`

  - `"ce-plugins-2026-09-01"`

  - `"spend-limit-reads-2026-09-26"`

  - `"telemetry-destinations-2026-08-11"`

  - `"webhooks-2026-10-07"`

  - `"admin-user-sign-out-2026-10-08"`

  - `"message-threads-2026-08-12"`

  - `"analytics-usage-cost-2026-08-24"`

  - `"experimental-claude-tag-2026-10-21"`

  - `"admin-ip-allowlist-2026-10-22"`

  - `"ce-claude-code-managed-settings-2026-10-06"`

  - `"ce-connectors-2026-09-16"`

  - `"ce-project-tags-2026-10-09"`

  - `"efs-2026-10-01"`

  - `"google-managed-data-controls-2026-09-01"`

  - `"mcp-client-2026-11-21"`

  - `"platform-efs-attestation-2026-11-05"`

  - `"resumption-2026-10-08"`

  - `"thinking-display-titles-2026-12-01"`

  - `"user-profiles-billing-2026-10-01"`

## Returns

- `data: array of BetaOrganizationTunnelCertificate`

  - `type: "tunnel_certificate"`

    Object type. Always `tunnel_certificate` for Tunnel Certificates.

    default: tunnel_certificate

  - `id: string`

    ID of the Tunnel Certificate.

  - `archived_at: string or null`

    RFC 3339 datetime string indicating when the certificate was archived, or
    `null` if it is not archived.

    format: date-time

  - `created_at: string`

    RFC 3339 datetime string indicating when the certificate was registered.

    format: date-time

  - `expires_at: string or null`

    RFC 3339 datetime string indicating when the certificate expires, or
    `null` if it does not expire.

    format: date-time

  - `fingerprint: string`

    The certificate's SHA-256 fingerprint, as a lowercase hex string.

  - `tunnel_id: string`

    ID of the Tunnel this certificate is registered against.

- `next_page: string or null`

  Opaque cursor for the next page, or `null` if there are no more results.

## Errors

Any method can also return the general [HTTP errors](https://platform.claude.com/docs/en/api/errors?sdk=http).

Each code below is the value of `error.details.error_code` in the response body.

- `sandbox_egress_restricted` (HTTP status 403)

  The request came from a Claude sandbox with restricted network access, which is not allowed to make this request. Send it from outside the sandbox, or from a sandbox with unrestricted network access.

## Example

```bash
curl https://api.anthropic.com/v1/organizations/tunnels/$TUNNEL_ID/certificates \
    -H 'anthropic-version: 2026-10-21' \
    -H 'anthropic-beta: mcp-tunnels-2026-05-19' \
    -H "Authorization: Bearer $ANTHROPIC_API_KEY"
```

### Response (200)

```json
{
  "data": [
    {
      "id": "tcrt_01JmWq4ZxnBvR7tKpY2sLdH9",
      "archived_at": "2024-11-01T23:59:27.427722Z",
      "created_at": "2024-10-30T23:58:27.427722Z",
      "expires_at": "2024-10-30T23:58:27.427722Z",
      "fingerprint": "9f86d081884c7d659a2feaa0c55ad015a3bf4f1b2b0b822cd15d6c15b0f00a08",
      "tunnel_id": "tnl_01Hx9Kp2RtQvMn3sWbYdLcF8",
      "type": "tunnel_certificate"
    }
  ],
  "next_page": "page_MjAyNS0wNS0xNFQwMDowMDowMFo="
}
```