---
title: List Tunnels
url: https://platform.claude.com/docs/en/api/beta/tunnels/list
---

# List Tunnels

**GET** `/v1/tunnels`

The Tunnels API is in research preview. It requires the `anthropic-beta: mcp-tunnels-2026-06-22` header and may change without a deprecation period. It supersedes the Admin API endpoints at `/v1/organizations/tunnels`, which remain available during a migration window.

Lists tunnels. Results are ordered by creation time, newest first; archived tunnels are excluded unless include_archived is set.

## Query parameters

- `include_archived: optional boolean`

  Whether to include archived tunnels in the results. Defaults to false.

- `limit: optional number`

  Maximum number of tunnels to return per page. Defaults to 20, maximum 1000.

  format: int32, maximum: 1000

- `page: optional string`

  Opaque pagination cursor from a previous `list_tunnels` response.

## Headers

- `"anthropic-version": optional string`

  The version of the Claude API you want to use.

  Read more about versioning and our version history [here](https://platform.claude.com/docs/en/api/versioning?sdk=http).

- `"anthropic-beta": optional array of AnthropicBeta`

  This endpoint is in beta: requests must send `mcp-tunnels-2026-06-22` in this header.

  - `string`

  - `"computer-use-2024-10-22"`

  - `"computer-use-2025-01-24"`

  - `"output-128k-2025-02-19"`

  - `"mcp-client-2025-04-04"`

  - `"mcp-client-2025-11-20"`

  - `"dev-full-thinking-2025-05-14"`

  - `"interleaved-thinking-2025-05-14"`

  - `"code-execution-2025-05-22"`

  - `"context-1m-2025-08-07"`

  - `"context-management-2025-06-27"`

  - `"model-context-window-exceeded-2025-08-26"`

  - `"fast-mode-2026-02-01"`

  - `"output-300k-2026-03-24"`

  - `"user-profiles-2026-03-24"`

  - `"user-profiles-2026-08-18"`

  - `"user-profiles-2026-09-04"`

  - `"advisor-tool-2026-03-01"`

  - `"managed-agents-2026-04-01"`

  - `"dreaming-2026-04-21"`

  - `"thinking-token-count-2026-05-13"`

  - `"server-side-fallback-2026-06-01"`

  - `"server-side-fallback-2026-07-01"`

  - `"fallback-credit-2026-06-01"`

  - `"fallback-credit-2026-07-01"`

  - `"agent-memory-2026-07-22"`

  - `"mid-conversation-tool-changes-2026-07-01"`

  - `"compact-2026-01-12"`

  - `"computer-use-2025-11-24"`

  - `"mcp-tunnels-2026-06-22"`

  - `"structured-outputs-2025-11-13"`

  - `"task-budgets-2026-03-13"`

  - `"thinking-display-updates-2026-08-18"`

  - `"mid-conversation-output-config-2026-07-01"`

  - `"thinking-binding-controls-2026-08-01"`

  - `"mid-conversation-system-clear-at-2026-08-21"`

  - `"compact-2026-09-04"`

  - `"inline-tools-2026-09-15"`

  - `"mcp-client-2026-09-15"`

  - `"ce-plugins-2026-09-01"`

  - `"spend-limit-reads-2026-09-26"`

  - `"telemetry-destinations-2026-08-11"`

  - `"webhooks-2026-10-07"`

  - `"admin-user-sign-out-2026-10-08"`

  - `"message-threads-2026-08-12"`

  - `"analytics-usage-cost-2026-08-24"`

  - `"experimental-claude-tag-2026-10-21"`

  - `"admin-ip-allowlist-2026-10-22"`

  - `"ce-claude-code-managed-settings-2026-10-06"`

  - `"ce-connectors-2026-09-16"`

  - `"ce-project-tags-2026-10-09"`

  - `"efs-2026-10-01"`

  - `"google-managed-data-controls-2026-09-01"`

  - `"mcp-client-2026-11-21"`

  - `"platform-efs-attestation-2026-11-05"`

  - `"resumption-2026-10-08"`

  - `"thinking-display-titles-2026-12-01"`

  - `"user-profiles-billing-2026-10-01"`

- `"anthropic-workspace-id": optional string`

  Optional header to select the Workspace for this request. The value is a Workspace ID (for example, `wrkspc_011CZkZaBF1tNoB5wlCeusgy`).

  Only needed for credentials that can act on more than one Workspace. A credential that belongs to a specific Workspace may omit it; if sent, it must match that Workspace.

## Returns

- `data: array of BetaTunnel`

  List of tunnels, ordered by created_at descending.

  - `type: "tunnel"`

  - `id: string`

    Unique identifier for the tunnel, prefixed with `tnl_`.

  - `archived_at: string or null`

    RFC 3339 datetime string indicating when the tunnel was archived. Null if it is not archived.

    format: date-time

  - `created_at: string`

    RFC 3339 datetime string indicating when the tunnel was created.

    format: date-time

  - `display_name: string or null`

    Human-readable name for the tunnel (1-255 characters). Null if unset or withheld.

  - `domain: string`

    Anthropic-assigned hostname for the tunnel. MCP server URLs whose host is a subdomain of this value are routed through the tunnel. Globally unique and never reused, even after the tunnel is archived.

- `next_page: string or null`

  Pagination cursor for the next page, or null if no more results.

## Example

```bash
curl https://api.anthropic.com/v1/tunnels \
    -H 'anthropic-version: 2026-10-21' \
    -H 'anthropic-beta: mcp-tunnels-2026-06-22' \
    -H "Authorization: Bearer $ANTHROPIC_API_KEY"
```

### Response (200)

```json
{
  "data": [
    {
      "id": "id",
      "archived_at": "2019-12-27T18:11:19.117Z",
      "created_at": "2019-12-27T18:11:19.117Z",
      "display_name": "display_name",
      "domain": "domain",
      "type": "tunnel"
    }
  ],
  "next_page": "next_page"
}
```