---
title: List Tunnels
url: https://platform.claude.com/docs/en/api/beta/organization/mcp_tunnels/list
---

# List Tunnels

**GET** `/v1/organizations/tunnels`

**Deprecated**

**Deprecated.** This Admin API endpoint is superseded by `/v1/tunnels` on the Claude API and will be removed after a migration window. New integrations should use [`/v1/tunnels`](https://platform.claude.com/docs/en/api/beta/tunnels?sdk=http) with the `anthropic-beta: mcp-tunnels-2026-06-22` header and a WIF token carrying the `workspace:manage_tunnels` scope. Existing integrations continue to work with the `mcp-tunnels-2026-05-19` header and `org:manage_tunnels` scope during the migration window.

List the organization's tunnels.

Results span the caller's organization, ordered by creation time
(newest first). Use `workspace_id` to filter to a single workspace;
archived tunnels are excluded unless `include_archived` is set.

## Query parameters

- `include_archived: optional boolean`

  Include archived tunnels in the results. Archived tunnels are excluded by
  default.

  default: false

- `limit: optional number`

  Maximum number of tunnels to return in a single page.

  default: 20, minimum: 1, maximum: 1000

- `page: optional string`

  Opaque pagination cursor from a previous response's `next_page`. Omit to
  fetch the first page.

- `workspace_id: optional string`

  Return only tunnels in this Workspace. Accepts a `wrkspc_`-prefixed
  Workspace ID; omit to list tunnels across all Workspaces.

## Headers

- `"anthropic-version": optional string`

  The version of the Claude API you want to use.

  Read more about versioning and our version history [here](https://platform.claude.com/docs/en/api/versioning?sdk=http).

- `"anthropic-beta": array of AnthropicBeta`

  This endpoint is in beta: requests must send `mcp-tunnels-2026-05-19` in this header.

  - `string`

  - `"computer-use-2024-10-22"`

  - `"computer-use-2025-01-24"`

  - `"output-128k-2025-02-19"`

  - `"mcp-client-2025-04-04"`

  - `"mcp-client-2025-11-20"`

  - `"dev-full-thinking-2025-05-14"`

  - `"interleaved-thinking-2025-05-14"`

  - `"code-execution-2025-05-22"`

  - `"context-1m-2025-08-07"`

  - `"context-management-2025-06-27"`

  - `"model-context-window-exceeded-2025-08-26"`

  - `"fast-mode-2026-02-01"`

  - `"output-300k-2026-03-24"`

  - `"user-profiles-2026-03-24"`

  - `"user-profiles-2026-08-18"`

  - `"user-profiles-2026-09-04"`

  - `"advisor-tool-2026-03-01"`

  - `"managed-agents-2026-04-01"`

  - `"dreaming-2026-04-21"`

  - `"thinking-token-count-2026-05-13"`

  - `"server-side-fallback-2026-06-01"`

  - `"server-side-fallback-2026-07-01"`

  - `"fallback-credit-2026-06-01"`

  - `"fallback-credit-2026-07-01"`

  - `"agent-memory-2026-07-22"`

  - `"mid-conversation-tool-changes-2026-07-01"`

  - `"compact-2026-01-12"`

  - `"computer-use-2025-11-24"`

  - `"mcp-tunnels-2026-06-22"`

  - `"structured-outputs-2025-11-13"`

  - `"task-budgets-2026-03-13"`

  - `"thinking-display-updates-2026-08-18"`

  - `"mid-conversation-output-config-2026-07-01"`

  - `"thinking-binding-controls-2026-08-01"`

  - `"mid-conversation-system-clear-at-2026-08-21"`

  - `"compact-2026-09-04"`

  - `"inline-tools-2026-09-15"`

  - `"mcp-client-2026-09-15"`

  - `"ce-plugins-2026-09-01"`

  - `"spend-limit-reads-2026-09-26"`

  - `"telemetry-destinations-2026-08-11"`

  - `"webhooks-2026-10-07"`

  - `"admin-user-sign-out-2026-10-08"`

  - `"message-threads-2026-08-12"`

  - `"analytics-usage-cost-2026-08-24"`

  - `"experimental-claude-tag-2026-10-21"`

  - `"admin-ip-allowlist-2026-10-22"`

  - `"ce-claude-code-managed-settings-2026-10-06"`

  - `"ce-connectors-2026-09-16"`

  - `"ce-project-tags-2026-10-09"`

  - `"efs-2026-10-01"`

  - `"google-managed-data-controls-2026-09-01"`

  - `"mcp-client-2026-11-21"`

  - `"platform-efs-attestation-2026-11-05"`

  - `"resumption-2026-10-08"`

  - `"thinking-display-titles-2026-12-01"`

  - `"user-profiles-billing-2026-10-01"`

## Returns

- `data: array of BetaOrganizationTunnel`

  - `type: "tunnel"`

    Object type. Always `tunnel` for Tunnels.

    default: tunnel

  - `id: string`

    ID of the Tunnel.

  - `archived_at: string or null`

    RFC 3339 datetime string indicating when the Tunnel was archived, or
    `null` if it is not archived.

    format: date-time

  - `created_at: string`

    RFC 3339 datetime string indicating when the Tunnel was created.

    format: date-time

  - `display_name: string or null`

    Human-readable name for the Tunnel (1–255 characters), or `null` if unset or
    withheld.

  - `domain: string`

    Anthropic-assigned hostname for the Tunnel. MCP server URLs whose host is a
    subdomain of this value are routed through the Tunnel. Globally unique and
    never reused, even after the Tunnel is archived.

  - `workspace_id: string or null`

    ID of the Workspace this Tunnel belongs to. May be `null` for a Tunnel in
    the default Workspace. A Tunnel never moves to another Workspace.

- `next_page: string or null`

  Opaque cursor for the next page, or `null` if there are no more results.

## Errors

Any method can also return the general [HTTP errors](https://platform.claude.com/docs/en/api/errors?sdk=http).

Each code below is the value of `error.details.error_code` in the response body.

- `sandbox_egress_restricted` (HTTP status 403)

  The request came from a Claude sandbox with restricted network access, which is not allowed to make this request. Send it from outside the sandbox, or from a sandbox with unrestricted network access.

## Example

```bash
curl https://api.anthropic.com/v1/organizations/tunnels \
    -H 'anthropic-version: 2026-10-21' \
    -H 'anthropic-beta: mcp-tunnels-2026-05-19' \
    -H "Authorization: Bearer $ANTHROPIC_API_KEY"
```

### Response (200)

```json
{
  "data": [
    {
      "id": "tnl_01Hx9Kp2RtQvMn3sWbYdLcF8",
      "archived_at": "2024-11-01T23:59:27.427722Z",
      "created_at": "2024-10-30T23:58:27.427722Z",
      "display_name": "Production",
      "domain": "a1b2c3d4.tunnel.anthropic.com",
      "type": "tunnel",
      "workspace_id": "wrkspc_01AbCdEfGhJkLmNpQrStUvWx"
    }
  ],
  "next_page": "page_MjAyNS0wNS0xNFQwMDowMDowMFo="
}
```