---
title: List User Activity
url: https://platform.claude.com/docs/en/api/beta/organization/analytics/users/list
---

# List User Activity

**GET** `/v1/organizations/analytics/users`

Get per-user activity for a given day, with cursor-based pagination.

Returns activity metrics for each user in the organization, sorted by email
address. Use `group_by[]` for per-RBAC-group aggregates, or `filter[]` to
scope results to specific members, groups, or a chat project. Available
to organizations on a Claude Enterprise plan. Requires an API key with
the `read:analytics` scope.

## Query parameters

- `date: optional string`

  UTC date in YYYY-MM-DD format. The day to get user activity for. Data is typically available with a 1-day lag (varies by query; the error for a too-recent date names the latest available day) and may be revised by a few percent over the following days. No earlier than 2026-01-01.

  format: date

- `ending_date: optional string`

  UTC date in YYYY-MM-DD format. End of the date range (exclusive); only valid with `starting_date`. Data is typically available with a 1-day lag (varies by query; the error for a too-recent date names the latest available day), so this can be at most today — which is also the default when omitted, resolved once when the first page is served and reused for the rest of the pagination sequence. At most 366 days after `starting_date`.

  format: date

- `"filter[]": optional array of string`

  Filters as `dimension:value`, e.g. `filter[]=rbac_group_id:{id}`. Repeat the param for OR within a dimension and across dimensions for AND. Supported dimensions on this endpoint: `project_id`, `rbac_group_id`, `user_id`. Value forms: `project_id` takes a tagged project id (`claude_proj_...`); `rbac_group_id` takes the tagged id (`rbac_group_...`, as emitted in responses and by the spend-limits API) or a bare group UUID, and matches users who held the group at any point during each covered UTC day (time-of-usage attribution); `user_id` takes a tagged user id (`user_...`), as emitted in responses. An unsupported dimension returns 400. At most 100 entries. A `project_id` filter limits each member's row to their claude.ai chat activity in that project and cannot be combined with `group_by[]` or an `rbac_group_id` filter. On these rows, every count in `chat_cowork_unified_metrics.sessions` is 0, because sessions are not measured per project. On any day a member sent a chat message in Chat and Cowork unified, all of that member's project activity for the day is counted in `chat_cowork_unified_metrics.chat` instead of `chat_metrics`.

  maxItems: 100

- `"group_by[]": optional array of BetaAnalyticsUserGroupBy`

  Dimensions to break results out by (e.g. `group_by[]=rbac_group_id`). Supported on this endpoint: `rbac_group_id`. Rows are already per-member, so the one supported grouping aggregates them per RBAC group instead. Grouped rows carry the requested dimension values as additional fields and paginate like ungrouped responses via `next_page`; an unsupported dimension returns 400. `rbac_group_id` attributes a user to every group they held at any point during each covered UTC day, so grouped rows are not an exclusive partition and can sum above org-level totals. At most 100 entries.

  maxItems: 100

- `limit: optional number`

  Number of results per page (1-1000, default 100).

  minimum: 1, maximum: 1000

- `order: optional BetaAnalyticsOrder`

  Sort direction: `asc` or `desc`. Defaults to `asc` for the endpoint's sort column and to `desc` when `order_by` names a metric (a top-N ranking). Applies to `order_by`, or to the endpoint's default sort field when `order_by` is omitted.

  - `"asc"`

  - `"desc"`

- `order_by: optional string`

  Sort field. Supported on this endpoint: `email_address`, `chat_cowork_unified_metrics.chat.message_count`, `chat_cowork_unified_metrics.sessions.action_count`, `chat_cowork_unified_metrics.sessions.artifacts_created_count`, `chat_cowork_unified_metrics.sessions.file_edit_count`, `chat_cowork_unified_metrics.sessions.message_count`, `chat_metrics.distinct_skills_used_count`, `chat_metrics.message_count`, `claude_code_metrics.core_metrics.artifacts_created_count`, `claude_code_metrics.core_metrics.commit_count`, `claude_code_metrics.core_metrics.distinct_session_count`, `claude_code_metrics.core_metrics.lines_of_code.added_count`, `claude_code_metrics.core_metrics.lines_of_code.removed_count`, `claude_code_metrics.core_metrics.pull_request_count`, `cowork_metrics.action_count`, `cowork_metrics.artifacts_created_count`, `cowork_metrics.distinct_connectors_used_count`, `cowork_metrics.distinct_plugins_used_count`, `cowork_metrics.distinct_session_count`, `cowork_metrics.file_edit_count`, `cowork_metrics.message_count`, `design_metrics.distinct_projects_used_count`, `design_metrics.distinct_session_count`, `design_metrics.message_count`, `last_activity_date`, `office_metrics.excel.distinct_session_count`, `office_metrics.excel.message_count`, `office_metrics.outlook.distinct_session_count`, `office_metrics.outlook.message_count`, `office_metrics.powerpoint.distinct_session_count`, `office_metrics.powerpoint.message_count`, `office_metrics.word.distinct_session_count`, `office_metrics.word.message_count`, `web_search_count`. An unsupported value returns 400. The default is `email_address`. Sending it, or `order` without `order_by`, returns 400 if the request also has `group_by[]`. `last_activity_date` can be used only with `starting_date`. The `chat_cowork_unified_metrics` values can be used only where Chat and Cowork unified is available. With a `project_id` filter, the only metrics supported are `chat_metrics.message_count`, `chat_cowork_unified_metrics.chat.message_count`, and `last_activity_date`.

- `page: optional string`

  Opaque cursor from a previous response's `next_page` field.

- `starting_date: optional string`

  UTC date in YYYY-MM-DD format. Start of a date range (inclusive). Enables rollup mode: one row per entity aggregated over the whole range — addable counters are summed across days, and a distinct count is never summed where summing could double-count (a field's range value is recomputed exactly over the window, approximate with typical error under 2%, null, or — for the creation-event counts, whose per-day values cannot overlap — a per-day sum that is itself exact; each field's own description says which). Use either `date` or `starting_date`, not both. Data is typically available with a 1-day lag (varies by query; the error for a too-recent date names the latest available day) and may be revised by a few percent over the following days. No earlier than 2026-01-01.

  format: date

## Headers

- `"anthropic-version": optional string`

  The version of the Claude API you want to use.

  Read more about versioning and our version history [here](https://platform.claude.com/docs/en/api/versioning?sdk=http).

## Returns

- `data: array of BetaAnalyticsUserActivity`

  - `chat_metrics: BetaAnalyticsChatMetrics`

    Claude.ai activity metrics for a single user on a given day.

    - `connectors_used_count: number`

      Number of MCP connector invocations.

    - `distinct_artifacts_created_count: number`

      Number of distinct artifacts created. Exact in date-range mode: a creation belongs to exactly one day, so the per-day counts never overlap and their sum over the window is the exact count of distinct creations in it.

    - `distinct_connectors_used_count: number or null`

      Distinct claude.ai connectors this user used. Excludes calls whose connector could not be identified and all calls from organizations with zero data retention. Approximate (typical error <2%) in date-range mode. Null on aggregated rows where a distinct count cannot be computed.

    - `distinct_conversation_count: number or null`

      Number of distinct conversations the user participated in. Approximate (typical error <2%) in date-range mode. Null on aggregated rows where a distinct count cannot be computed.

    - `distinct_files_uploaded_count: number or null`

      Number of distinct files linked to the user. This includes files they upload and images Claude's tools return while it works, but usually not files Claude delivers to them in Chat. An image or PDF uploaded to a chat while code execution and file creation is on often counts as two files. Long text pasted into Chat usually counts as one file. Approximate (typical error <2%) in date-range mode. Null on aggregated rows where a distinct count cannot be computed.

    - `distinct_projects_created_count: number`

      Number of distinct projects created. Exact in date-range mode: a creation belongs to exactly one day, so the per-day counts never overlap and their sum over the window is the exact count of distinct creations in it.

    - `distinct_projects_used_count: number or null`

      Number of distinct projects used. Approximate (typical error <2%) in date-range mode. Null on aggregated rows where a distinct count cannot be computed.

    - `distinct_shared_artifacts_viewed_count: number or null`

      Number of distinct shared artifacts the user viewed. Approximate (typical error <2%) in date-range mode. Null on aggregated rows where a distinct count cannot be computed.

    - `distinct_skills_used_count: number or null`

      Number of distinct skills used. Approximate (typical error <2%) in date-range mode. Null on aggregated rows where a distinct count cannot be computed.

    - `message_count: number`

      Number of messages sent

    - `shared_conversations_viewed_count: number`

      Number of times the user opened a shared conversation in a project

    - `thinking_message_count: number`

      Number of messages that used extended thinking

  - `claude_apps_tagged_request_count: number or null`

    Number of the user's requests to Claude models that ran under a tag, across all products. A request in a project counts if the project has a tag. Any other request counts if its chat or session has one. A recent day's count can still grow. Null if tags aren't available to the organization, the date range is over 31 days, rows are grouped, the request filters by `rbac_group_id` or `project_id`, or the counts can't be read.

  - `claude_code_metrics: BetaAnalyticsClaudeCodeMetrics`

    Claude Code activity metrics for a single user on a given day.

    - `core_metrics: BetaAnalyticsCoreCodeMetrics`

      Core Claude Code activity metrics for a single user on a given day.

      - `artifacts_created_count: number`

        Number of artifacts created in Claude Code sessions: an artifact counts once, on the day a session first saves it. Counted from 2026-08-17; 0 on earlier days. Exact in date-range mode: a creation belongs to exactly one day, so the per-day counts never overlap and their sum over the window is the exact count of distinct creations in it.

      - `commit_count: number`

        Number of commits made via Claude Code

      - `distinct_session_count: number or null`

        Number of distinct Claude Code sessions. On aggregated rows and in date-range mode: summed per-day distinct counts. A session essentially never spans a UTC day, so the sum is in practice the true distinct count.

      - `lines_of_code: BetaAnalyticsLinesOfCode`

        Lines of code added and removed via Claude Code.

        - `added_count: number`

          Lines of code added

        - `removed_count: number`

          Lines of code removed

      - `pull_request_count: number`

        Number of pull requests created via Claude Code

    - `tool_actions: BetaAnalyticsToolActions`

      Per-tool accepted/rejected counts for Claude Code file modification tools.

      - `edit_tool: BetaAnalyticsToolActionCounts`

        Accepted/rejected counts for a single Claude Code tool type.

        - `accepted_count: number`

          Number of tool proposals accepted

        - `rejected_count: number`

          Number of tool proposals rejected

      - `multi_edit_tool: BetaAnalyticsToolActionCounts`

        Accepted/rejected counts for a single Claude Code tool type.

      - `notebook_edit_tool: BetaAnalyticsToolActionCounts`

        Accepted/rejected counts for a single Claude Code tool type.

      - `write_tool: BetaAnalyticsToolActionCounts`

        Accepted/rejected counts for a single Claude Code tool type.

  - `connector_file_download_count: number or null`

    Number of completed connector file downloads by the user, into any product. File content that a connector takes or returns inside a tool call does not count, which leaves out the Google Drive, Gmail and Microsoft 365 connectors. A transfer on a day when the user had no other activity is not reported. Null if the organization has a customer-managed encryption key, on a row filtered by project, when no covered day was measured, and when the value cannot be read for the request. Counted from 2026-12-14; a date range that starts earlier covers only the days since.

  - `connector_file_upload_count: number or null`

    Number of completed connector file uploads by the user, from any product. File content that a connector takes or returns inside a tool call does not count, which leaves out the Google Drive, Gmail and Microsoft 365 connectors. A transfer on a day when the user had no other activity is not reported. Null if the organization has a customer-managed encryption key, on a row filtered by project, when no covered day was measured, and when the value cannot be read for the request. Counted from 2026-12-14; a date range that starts earlier covers only the days since.

  - `cowork_metrics: BetaAnalyticsCoworkMetrics`

    Cowork activity metrics for a single user on a given day.

    - `action_count: number`

      Number of tool actions completed in Cowork sessions

    - `artifacts_created_count: number`

      Number of artifacts created in Cowork sessions: an artifact counts once, on the day a session first saves it. Counted from 2026-08-17; 0 on earlier days. Exact in date-range mode: a creation belongs to exactly one day, so the per-day counts never overlap and their sum over the window is the exact count of distinct creations in it.

    - `connectors_used_count: number`

      Total number of connector invocations in Cowork sessions

    - `dispatch_turn_count: number`

      Number of Dispatch (background agent) turns completed

    - `distinct_connectors_used_count: number or null`

      Number of distinct connectors used in Cowork sessions. Approximate (typical error <2%) in date-range mode. Null on aggregated rows where a distinct count cannot be computed.

    - `distinct_plugins_used_count: number or null`

      Number of distinct plugins used in Cowork sessions. Null while Cowork plugin-use metrics are not enabled for this organization. Approximate (typical error <2%) in date-range mode. Null on aggregated rows where a distinct count cannot be computed.

    - `distinct_session_count: number or null`

      Number of distinct Cowork sessions. Approximate (typical error <2%) in date-range mode. Null on aggregated rows where a distinct count cannot be computed.

    - `distinct_skills_used_count: number or null`

      Number of distinct skills used in Cowork sessions. Approximate (typical error <2%) in date-range mode. Null on aggregated rows where a distinct count cannot be computed.

    - `edit_tool_count: number or null`

      Number of successful Edit tool calls in Cowork sessions. Null while the file-edit metrics are not enabled for this organization.

    - `file_edit_count: number or null`

      Number of successful file-edit tool calls (Edit, MultiEdit, Write, NotebookEdit) in Cowork sessions. Null, never 0, while the file-edit metrics are not enabled for this organization.

    - `message_count: number`

      Number of messages sent in Cowork sessions

    - `multi_edit_tool_count: number or null`

      Number of successful MultiEdit tool calls in Cowork sessions. Null while the file-edit metrics are not enabled for this organization.

    - `notebook_edit_tool_count: number or null`

      Number of successful NotebookEdit tool calls in Cowork sessions. Null while the file-edit metrics are not enabled for this organization.

    - `plugins_used_count: number or null`

      Total number of plugin invocations in Cowork sessions. Null while Cowork plugin-use metrics are not enabled for this organization.

    - `sessions_with_file_edits_count: number or null`

      Number of distinct Cowork sessions with at least one successful file-edit tool call. Null while the file-edit metrics are not enabled for this organization. Approximate (typical error <2%) in date-range mode. Null on aggregated rows where a distinct count cannot be computed.

    - `skills_used_count: number`

      Total number of skill invocations in Cowork sessions

    - `write_tool_count: number or null`

      Number of successful Write tool calls in Cowork sessions. Null while the file-edit metrics are not enabled for this organization.

  - `design_metrics: BetaAnalyticsDesignMetrics`

    Claude Design activity metrics for a single user on a given day.

    - `distinct_projects_created_count: number`

      Number of distinct Claude Design projects created. Exact in date-range mode: a creation belongs to exactly one day, so the per-day counts never overlap and their sum over the window is the exact count of distinct creations in it.

    - `distinct_projects_used_count: number or null`

      Number of distinct Claude Design projects the user worked in. Approximate (typical error <2%) in date-range mode. Null on aggregated rows where a distinct count cannot be computed.

    - `distinct_session_count: number or null`

      Number of distinct Claude Design sessions. Approximate (typical error <2%) in date-range mode. Null on aggregated rows where a distinct count cannot be computed.

    - `message_count: number`

      Number of messages sent in Claude Design sessions

  - `distinct_user_count: number or null`

    Number of distinct active users represented by this row. Only set for grouped rollups (`group_by[]`); null for per-user rows. In date-range mode, recomputed as an exact distinct count of the group's active members over the requested window, never a sum of per-day values.

  - `office_metrics: BetaAnalyticsOfficeMetrics`

    Office Agent activity metrics for a single user on a given day, broken out by Office product.

    - `excel: BetaAnalyticsOfficeProductMetrics`

      Office Agent activity metrics for a single user on a given day within one Office product.

      - `connectors_used_count: number`

        Number of MCP connector invocations

      - `distinct_connectors_used_count: number or null`

        Number of distinct MCP connectors used. Approximate (typical error <2%) in date-range mode. Null on aggregated rows where a distinct count cannot be computed.

      - `distinct_session_count: number or null`

        Number of distinct Office Agent sessions. Approximate (typical error <2%) in date-range mode. Null on aggregated rows where a distinct count cannot be computed.

      - `distinct_skills_used_count: number or null`

        Number of distinct skills used. Approximate (typical error <2%) in date-range mode. Null on aggregated rows where a distinct count cannot be computed.

      - `message_count: number`

        Number of messages sent

      - `skills_used_count: number`

        Number of skill invocations

    - `outlook: BetaAnalyticsOfficeProductMetrics`

      Office Agent activity metrics for a single user on a given day within one Office product.

    - `powerpoint: BetaAnalyticsOfficeProductMetrics`

      Office Agent activity metrics for a single user on a given day within one Office product.

    - `word: BetaAnalyticsOfficeProductMetrics`

      Office Agent activity metrics for a single user on a given day within one Office product.

  - `science_metrics: BetaAnalyticsScienceMetrics`

    Claude Science activity metrics for a single user on a given day.

    - `delegation_count: number`

      Number of delegations (handoffs to a specialized agent) in Claude Science sessions

    - `distinct_session_count: number or null`

      Number of distinct Claude Science sessions. Approximate (typical error <2%) in date-range mode. Null on aggregated rows where a distinct count cannot be computed.

    - `message_count: number`

      Number of messages sent in Claude Science sessions

    - `remote_compute_job_count: number`

      Number of remote compute jobs launched from Claude Science sessions

    - `skills_used_count: number`

      Total number of skill invocations in Claude Science sessions

  - `user: BetaAnalyticsUser or null`

    The user this row describes. Null on rows aggregated across users.

    - `type: "user"`

      Object type. Always `user`.

      default: user

    - `id: string`

      Tagged user identifier (e.g. `user_...`)

    - `email_address: string`

      Email address of the user

  - `web_search_count: number`

    Number of web searches performed

  - `chat_cowork_unified_metrics: optional BetaAnalyticsChatCoworkUnifiedMetrics or null`

    Activity recorded while the member had Chat and Cowork unified (Cowork's features inside claude.ai chat) turned on, split into `chat` (chat activity) and `sessions` (Cowork activity). Omitted from the response where Chat and Cowork unified is not available.

    - `chat: BetaAnalyticsChatCoworkUnifiedChatMetrics`

      Chat activity recorded while members had Chat and Cowork unified turned
      on.

      - `connectors_used_count: number`

        Same measure as `chat_metrics.connectors_used_count`, for activity recorded while members had Chat and Cowork unified turned on.

      - `distinct_artifacts_created_count: number`

        Same measure as `chat_metrics.distinct_artifacts_created_count`, for activity recorded while members had Chat and Cowork unified turned on. Exact in date-range mode: a creation belongs to exactly one day, so the per-day counts never overlap and their sum over the window is the exact count of distinct creations in it.

      - `distinct_connectors_used_count: number or null`

        Same measure as `chat_metrics.distinct_connectors_used_count`, for activity recorded while members had Chat and Cowork unified turned on. Approximate (typical error <2%) in date-range mode. Null on aggregated rows where a distinct count cannot be computed.

      - `distinct_conversation_count: number or null`

        Number of distinct chat conversations the user participated in while they had Chat and Cowork unified turned on. A chat can be left out on a day when all its messages count in `sessions.message_count`. Approximate (typical error <2%) in date-range mode. Null on aggregated rows where a distinct count cannot be computed.

      - `distinct_files_uploaded_count: number or null`

        Number of distinct files linked to the user while they had Chat and Cowork unified turned on, such as files they upload and images Claude's tools return while it works. Unlike `chat_metrics.distinct_files_uploaded_count`, it often includes files Claude delivers to them in Chat. Long text pasted into Chat usually counts as one file. Approximate (typical error <2%) in date-range mode. Null on aggregated rows where a distinct count cannot be computed.

      - `distinct_projects_created_count: number`

        Same measure as `chat_metrics.distinct_projects_created_count`, for activity recorded while members had Chat and Cowork unified turned on. Exact in date-range mode: a creation belongs to exactly one day, so the per-day counts never overlap and their sum over the window is the exact count of distinct creations in it.

      - `distinct_projects_used_count: number or null`

        Same measure as `chat_metrics.distinct_projects_used_count`, for activity recorded while members had Chat and Cowork unified turned on. Approximate (typical error <2%) in date-range mode. Null on aggregated rows where a distinct count cannot be computed.

      - `distinct_shared_artifacts_viewed_count: number or null`

        Always null: shared-artifact views are not currently measured.

      - `distinct_skills_used_count: number or null`

        Same measure as `chat_metrics.distinct_skills_used_count`, for activity recorded while members had Chat and Cowork unified turned on. Approximate (typical error <2%) in date-range mode. Null on aggregated rows where a distinct count cannot be computed.

      - `message_count: number`

        Number of chat messages sent while members had Chat and Cowork unified
        turned on. A chat can start counting as a Cowork session, for example when
        Claude runs code or edits a file in it. Later messages in that chat can then
        count in `sessions.message_count` instead of here. So don't compare this
        count directly with `chat_metrics.message_count`.

      - `shared_conversations_viewed_count: number`

        Same measure as `chat_metrics.shared_conversations_viewed_count`, for activity recorded while members had Chat and Cowork unified turned on.

      - `thinking_message_count: number`

        Number of chat messages that used extended thinking while members had
        Chat and Cowork unified turned on. It leaves out messages that count in
        `sessions.message_count`, and `sessions` has no thinking count.

    - `sessions: BetaAnalyticsChatCoworkUnifiedSessionsMetrics`

      Cowork session activity recorded while members had Chat and Cowork
      unified turned on.

      - `action_count: number`

        Same measure as `cowork_metrics.action_count`, for activity recorded while members had Chat and Cowork unified turned on.

      - `artifacts_created_count: number`

        Same measure as `cowork_metrics.artifacts_created_count`, for activity recorded while members had Chat and Cowork unified turned on. Exact in date-range mode: a creation belongs to exactly one day, so the per-day counts never overlap and their sum over the window is the exact count of distinct creations in it.

      - `connectors_used_count: number`

        Same measure as `cowork_metrics.connectors_used_count`, for activity recorded while members had Chat and Cowork unified turned on.

      - `dispatch_turn_count: number`

        Same measure as `cowork_metrics.dispatch_turn_count`, for activity recorded while members had Chat and Cowork unified turned on.

      - `distinct_connectors_used_count: number or null`

        Same measure as `cowork_metrics.distinct_connectors_used_count`, for activity recorded while members had Chat and Cowork unified turned on. Approximate (typical error <2%) in date-range mode. Null on aggregated rows where a distinct count cannot be computed.

      - `distinct_plugins_used_count: number or null`

        Same measure as `cowork_metrics.distinct_plugins_used_count`, for activity recorded while members had Chat and Cowork unified turned on. Approximate (typical error <2%) in date-range mode. Null on aggregated rows where a distinct count cannot be computed.

      - `distinct_session_count: number or null`

        Same measure as `cowork_metrics.distinct_session_count`, for activity recorded while members had Chat and Cowork unified turned on. Approximate (typical error <2%) in date-range mode. Null on aggregated rows where a distinct count cannot be computed.

      - `distinct_skills_used_count: number or null`

        Same measure as `cowork_metrics.distinct_skills_used_count`, for activity recorded while members had Chat and Cowork unified turned on. Approximate (typical error <2%) in date-range mode. Null on aggregated rows where a distinct count cannot be computed.

      - `edit_tool_count: number or null`

        Same measure as `cowork_metrics.edit_tool_count`, for activity recorded while members had Chat and Cowork unified turned on.

      - `file_edit_count: number or null`

        Same measure as `cowork_metrics.file_edit_count`, for activity recorded while members had Chat and Cowork unified turned on.

      - `message_count: number`

        Same measure as `cowork_metrics.message_count`, for activity recorded while members had Chat and Cowork unified turned on.

      - `multi_edit_tool_count: number or null`

        Same measure as `cowork_metrics.multi_edit_tool_count`, for activity recorded while members had Chat and Cowork unified turned on. Claude no longer has a multi-edit tool, so expect 0 when not null; each edit is now a separate Edit tool call, counted in `edit_tool_count` and `file_edit_count`.

      - `notebook_edit_tool_count: number or null`

        Same measure as `cowork_metrics.notebook_edit_tool_count`, for activity recorded while members had Chat and Cowork unified turned on.

      - `plugins_used_count: number or null`

        Same measure as `cowork_metrics.plugins_used_count`, for activity recorded while members had Chat and Cowork unified turned on.

      - `sessions_with_file_edits_count: number or null`

        Same measure as `cowork_metrics.sessions_with_file_edits_count`, for activity recorded while members had Chat and Cowork unified turned on. Approximate (typical error <2%) in date-range mode. Null on aggregated rows where a distinct count cannot be computed.

      - `skills_used_count: number`

        Same measure as `cowork_metrics.skills_used_count`, for activity recorded while members had Chat and Cowork unified turned on.

      - `write_tool_count: number or null`

        Same measure as `cowork_metrics.write_tool_count`, for activity recorded while members had Chat and Cowork unified turned on.

  - `claude_tag_metrics: optional BetaAnalyticsClaudeTagMetrics or null`

    Claude Tag activity in Slack by a user who has linked a Claude account. Activity by Slack users who have not linked an account appears only in the `/summaries` Claude Tag counts, so these rows do not add up to those counts. Omitted from the response on deployments that do not offer Claude Tag reporting.

    - `active_day_count: number or null`

      1 on a day the user was active in Claude Tag in Slack, otherwise 0. Summed over the window in date-range mode, so it is the number of active days; on grouped rows, the total of each member's active days. Null when Claude Tag data cannot be read for the request. Otherwise, 0 on a row filtered by project, and null on any other row when no covered day was measured.

    - `active_message_count: number or null`

      Number of the user's Slack messages that made them active: @-mentions, direct messages, group direct message asks, and thread posts Claude answered. Other messages are not counted. Null when Claude Tag data cannot be read for the request. Otherwise, 0 on a row filtered by project, and null on any other row when no covered day was measured.

  - `last_activity_date: optional string or null`

    Most recent UTC day (YYYY-MM-DD) on which the user had any counted activity, within the requested window: equal to the requested `date` in single-day mode, and to the latest active day from `starting_date` (inclusive) to `ending_date` (exclusive) in date-range rollup mode — never a day earlier than the window start. On filtered requests (`filter[]`) only days matching the filter count: with `filter[]=rbac_group_id:{id}` it is the last day the user was active while a member of that group, consistent with the row's other metrics. On grouped (`group_by[]`) rows it is the latest day any member of the group was active (the requested `date` in single-day mode). Omitted from the response while last-activity reporting is not enabled for this organization.

    format: date

  - `rbac_group_id: optional string or null`

    Tagged RBAC group identifier (`rbac_group_...`), matching the spend-limits API spelling. Present only when the request grouped by `rbac_group_id`.

  - `rbac_group_name: optional string or null`

    Resolved RBAC group display name, alongside `rbac_group_id` when name resolution is available. Null if the group has been deleted or its name could not be resolved; `rbac_group_id` remains the stable key.

- `next_page: string or null`

  Opaque cursor for the next page, or null if no more results

## Example

```bash
curl https://api.anthropic.com/v1/organizations/analytics/users \
    -H 'anthropic-version: 2026-10-21' \
    -H "Authorization: Bearer $ANTHROPIC_API_KEY"
```

### Response (200)

```json
{
  "data": [
    {
      "chat_metrics": {
        "connectors_used_count": 0,
        "distinct_artifacts_created_count": 0,
        "distinct_connectors_used_count": 0,
        "distinct_conversation_count": 0,
        "distinct_files_uploaded_count": 0,
        "distinct_projects_created_count": 0,
        "distinct_projects_used_count": 0,
        "distinct_shared_artifacts_viewed_count": 0,
        "distinct_skills_used_count": 0,
        "message_count": 0,
        "shared_conversations_viewed_count": 0,
        "thinking_message_count": 0
      },
      "claude_apps_tagged_request_count": 0,
      "claude_code_metrics": {
        "core_metrics": {
          "artifacts_created_count": 0,
          "commit_count": 0,
          "distinct_session_count": 0,
          "lines_of_code": {
            "added_count": 0,
            "removed_count": 0
          },
          "pull_request_count": 0
        },
        "tool_actions": {
          "edit_tool": {
            "accepted_count": 0,
            "rejected_count": 0
          },
          "multi_edit_tool": {
            "accepted_count": 0,
            "rejected_count": 0
          },
          "notebook_edit_tool": {
            "accepted_count": 0,
            "rejected_count": 0
          },
          "write_tool": {
            "accepted_count": 0,
            "rejected_count": 0
          }
        }
      },
      "connector_file_download_count": 0,
      "connector_file_upload_count": 0,
      "cowork_metrics": {
        "action_count": 0,
        "artifacts_created_count": 0,
        "connectors_used_count": 0,
        "dispatch_turn_count": 0,
        "distinct_connectors_used_count": 0,
        "distinct_plugins_used_count": 0,
        "distinct_session_count": 0,
        "distinct_skills_used_count": 0,
        "edit_tool_count": 0,
        "file_edit_count": 0,
        "message_count": 0,
        "multi_edit_tool_count": 0,
        "notebook_edit_tool_count": 0,
        "plugins_used_count": 0,
        "sessions_with_file_edits_count": 0,
        "skills_used_count": 0,
        "write_tool_count": 0
      },
      "design_metrics": {
        "distinct_projects_created_count": 0,
        "distinct_projects_used_count": 0,
        "distinct_session_count": 0,
        "message_count": 0
      },
      "distinct_user_count": 0,
      "office_metrics": {
        "excel": {
          "connectors_used_count": 0,
          "distinct_connectors_used_count": 0,
          "distinct_session_count": 0,
          "distinct_skills_used_count": 0,
          "message_count": 0,
          "skills_used_count": 0
        },
        "outlook": {
          "connectors_used_count": 0,
          "distinct_connectors_used_count": 0,
          "distinct_session_count": 0,
          "distinct_skills_used_count": 0,
          "message_count": 0,
          "skills_used_count": 0
        },
        "powerpoint": {
          "connectors_used_count": 0,
          "distinct_connectors_used_count": 0,
          "distinct_session_count": 0,
          "distinct_skills_used_count": 0,
          "message_count": 0,
          "skills_used_count": 0
        },
        "word": {
          "connectors_used_count": 0,
          "distinct_connectors_used_count": 0,
          "distinct_session_count": 0,
          "distinct_skills_used_count": 0,
          "message_count": 0,
          "skills_used_count": 0
        }
      },
      "science_metrics": {
        "delegation_count": 0,
        "distinct_session_count": 0,
        "message_count": 0,
        "remote_compute_job_count": 0,
        "skills_used_count": 0
      },
      "user": {
        "id": "id",
        "email_address": "email_address",
        "type": "user"
      },
      "web_search_count": 0,
      "chat_cowork_unified_metrics": {
        "chat": {
          "connectors_used_count": 0,
          "distinct_artifacts_created_count": 0,
          "distinct_connectors_used_count": 0,
          "distinct_conversation_count": 0,
          "distinct_files_uploaded_count": 0,
          "distinct_projects_created_count": 0,
          "distinct_projects_used_count": 0,
          "distinct_shared_artifacts_viewed_count": 0,
          "distinct_skills_used_count": 0,
          "message_count": 0,
          "shared_conversations_viewed_count": 0,
          "thinking_message_count": 0
        },
        "sessions": {
          "action_count": 0,
          "artifacts_created_count": 0,
          "connectors_used_count": 0,
          "dispatch_turn_count": 0,
          "distinct_connectors_used_count": 0,
          "distinct_plugins_used_count": 0,
          "distinct_session_count": 0,
          "distinct_skills_used_count": 0,
          "edit_tool_count": 0,
          "file_edit_count": 0,
          "message_count": 0,
          "multi_edit_tool_count": 0,
          "notebook_edit_tool_count": 0,
          "plugins_used_count": 0,
          "sessions_with_file_edits_count": 0,
          "skills_used_count": 0,
          "write_tool_count": 0
        }
      },
      "claude_tag_metrics": {
        "active_day_count": 0,
        "active_message_count": 0
      },
      "last_activity_date": "2019-12-27",
      "rbac_group_id": "rbac_group_id",
      "rbac_group_name": "rbac_group_name"
    }
  ],
  "next_page": "next_page"
}
```