---
title: List User Profiles
url: https://platform.claude.com/docs/en/api/beta/user_profiles/list
---

# List User Profiles

**GET** `/v1/user_profiles`

List the user profiles in your organization, newest first by default.

See the [User profiles guide](https://platform.claude.com/docs/en/manage-claude/user-profiles?sdk=http) for how to set up and manage profiles.

## Query parameters

- `"enforcement_status[]": optional array of BetaUserProfileEnforcementStatus`

  Return only the user profiles whose `enforcement_status` is one of these values: `unrestricted`, `pending`, `restricted` or `banned`. Repeat the parameter to match any of several. With it set, a page may hold fewer than `limit` profiles, or none, and still carry a `next_page`: the service examines a bounded number of profiles per request, and only a null `next_page` means the listing is complete. Rejected with `invalid_request_error` under the `user-profiles-2026-09-04` and earlier beta headers. Fails with `overloaded_error` when a profile's enforcement actions cannot be read for the moment.

  - `"unrestricted"`

  - `"pending"`

  - `"restricted"`

  - `"banned"`

- `limit: optional number`

  The maximum number of user profiles to return, from 1 to 100. Defaults to 20.

  format: int32, maximum: 100

- `order: optional "asc" or "desc"`

  The sort direction, applied to the field that `order_by` selects. Defaults to `desc`.

  - `"asc"`

    Oldest first when `order_by` is `created_at`, or names in ascending order when `order_by` is `name`.

  - `"desc"`

    Newest first when `order_by` is `created_at`, or names in descending order when `order_by` is `name`. This is the default.

- `order_by: optional "created_at" or "name"`

  The field to sort user profiles by, in the direction that `order` sets. Defaults to `created_at`.

  - `"created_at"`

    Sort by when each user profile was created. This is the default.

  - `"name"`

    Sort by `name`, ignoring the case of ASCII letters. Profiles without a name come last in either direction.

- `page: optional string`

  The cursor for the page to return, taken from `next_page` in a previous response.

  Leave it out to get the first page.

## Headers

- `"anthropic-version": optional string`

  The version of the Claude API you want to use.

  Read more about versioning and our version history [here](https://platform.claude.com/docs/en/api/versioning?sdk=http).

- `"anthropic-beta": optional array of AnthropicBeta`

  Optional header to specify the beta version(s) you want to use.

  - `string`

  - `"computer-use-2024-10-22"`

  - `"computer-use-2025-01-24"`

  - `"output-128k-2025-02-19"`

  - `"mcp-client-2025-04-04"`

  - `"mcp-client-2025-11-20"`

  - `"dev-full-thinking-2025-05-14"`

  - `"interleaved-thinking-2025-05-14"`

  - `"code-execution-2025-05-22"`

  - `"context-1m-2025-08-07"`

  - `"context-management-2025-06-27"`

  - `"model-context-window-exceeded-2025-08-26"`

  - `"fast-mode-2026-02-01"`

  - `"output-300k-2026-03-24"`

  - `"user-profiles-2026-03-24"`

  - `"user-profiles-2026-08-18"`

  - `"user-profiles-2026-09-04"`

  - `"advisor-tool-2026-03-01"`

  - `"managed-agents-2026-04-01"`

  - `"dreaming-2026-04-21"`

  - `"thinking-token-count-2026-05-13"`

  - `"server-side-fallback-2026-06-01"`

  - `"server-side-fallback-2026-07-01"`

  - `"fallback-credit-2026-06-01"`

  - `"fallback-credit-2026-07-01"`

  - `"agent-memory-2026-07-22"`

  - `"mid-conversation-tool-changes-2026-07-01"`

  - `"compact-2026-01-12"`

  - `"computer-use-2025-11-24"`

  - `"mcp-tunnels-2026-06-22"`

  - `"structured-outputs-2025-11-13"`

  - `"task-budgets-2026-03-13"`

  - `"thinking-display-updates-2026-08-18"`

  - `"mid-conversation-output-config-2026-07-01"`

  - `"thinking-binding-controls-2026-08-01"`

  - `"mid-conversation-system-clear-at-2026-08-21"`

  - `"compact-2026-09-04"`

  - `"inline-tools-2026-09-15"`

  - `"mcp-client-2026-09-15"`

  - `"ce-plugins-2026-09-01"`

  - `"spend-limit-reads-2026-09-26"`

  - `"telemetry-destinations-2026-08-11"`

  - `"webhooks-2026-10-07"`

  - `"admin-user-sign-out-2026-10-08"`

  - `"message-threads-2026-08-12"`

  - `"analytics-usage-cost-2026-08-24"`

  - `"experimental-claude-tag-2026-10-21"`

  - `"admin-ip-allowlist-2026-10-22"`

  - `"ce-claude-code-managed-settings-2026-10-06"`

  - `"ce-connectors-2026-09-16"`

  - `"ce-project-tags-2026-10-09"`

  - `"efs-2026-10-01"`

  - `"google-managed-data-controls-2026-09-01"`

  - `"mcp-client-2026-11-21"`

  - `"platform-efs-attestation-2026-11-05"`

  - `"resumption-2026-10-08"`

  - `"thinking-display-titles-2026-12-01"`

  - `"user-profiles-billing-2026-10-01"`

- `"anthropic-workspace-id": optional string`

  Optional header to select the Workspace for this request. The value is a Workspace ID (for example, `wrkspc_011CZkZaBF1tNoB5wlCeusgy`).

  Only needed for credentials that can act on more than one Workspace. A credential that belongs to a specific Workspace may omit it; if sent, it must match that Workspace.

## Returns

- `data: array of BetaUserProfile`

  User profiles on this page.

  - `type: "user_profile"`

    Object type. Always `user_profile`.

  - `id: string`

    Unique identifier for this user profile, prefixed `uprof_`.

  - `access_type: "application" or "passthrough"`

    How the platform uses the API for this entity: `application` (default) or `passthrough`. Absent under the legacy `user-profiles-2026-03-24` beta header.

    - `"application"`

      The user profile represents an individual end-user of a product that the platform builds on the API. New profiles get this value by default.

    - `"passthrough"`

      The user profile represents a company that the platform resells Claude access to.

  - `created_at: string`

    When this user profile was created, in RFC 3339 format.

    format: date-time

  - `enforcement_actions: array of BetaUserProfileEnforcementAction`

    The enforcement actions open on this profile; empty when none is open. Absent under the `user-profiles-2026-09-04` and earlier beta headers.

    - `BetaUserProfileEnforcementActionRestriction object`

      Anthropic has limited how it serves the end user until the action is resolved. The end user may still be served in part.

      - `type: "restriction"`

      - `id: string`

        The action's ID (`enac_...`), stable while the action is open.

      - `action: BetaUserProfileEnforcementActionNextStep or null`

        The next step on the action: `verify` or `null`. `verify`: the end user can clear it now by passing an identity check. `null`: there is nothing the end user can do now to clear it, including while Anthropic reviews an identity check the end user submitted.

      - `expires_at: string or null`

        When the action ends on its own, in RFC 3339 format; it stops showing once this time has passed. `null` when it has no end date, and always `null` when `reason` is `account_compromise`.

        format: date-time

      - `opened_at: string`

        When Anthropic opened the action, in RFC 3339 format.

        format: date-time

      - `reason: BetaUserProfileEnforcementActionReason`

        Why Anthropic placed the limit: `unsupported_region`, `fraud_or_abuse`, `high_harm`, `usage_policy_violation`, `account_compromise` or `unspecified`.

        - `"unsupported_region"`

        - `"fraud_or_abuse"`

        - `"high_harm"`

        - `"usage_policy_violation"`

        - `"account_compromise"`

        - `"unspecified"`

    - `BetaUserProfileEnforcementActionBan object`

      Anthropic has stopped serving the end user where the ban applies and does not plan to serve them there again.

      - `type: "ban"`

      - `id: string`

        The action's ID (`enac_...`), stable while the action is open.

      - `action: BetaUserProfileEnforcementActionNextStep or null`

        Always `null`: the end user cannot clear a ban.

      - `expires_at: string or null`

        Always `null`: a ban has no end date.

        format: date-time

      - `opened_at: string`

        When Anthropic opened the action, in RFC 3339 format.

        format: date-time

      - `reason: BetaUserProfileEnforcementActionReason`

        Why Anthropic placed the limit: `unsupported_region`, `fraud_or_abuse`, `high_harm`, `usage_policy_violation`, `account_compromise` or `unspecified`.

  - `enforcement_status: BetaUserProfileEnforcementStatus`

    Anthropic's enforcement status of this profile, from its open enforcement actions and any identity check under review, by the first rule that applies: `banned` while any open action is a `ban`; `pending` while a restriction that an identity check can clear is open, the end user has submitted that check, Anthropic's review of it has not ended, and no open action's `reason` is `account_compromise`; `restricted` while any action is open; `unrestricted` while none is. Absent under the `user-profiles-2026-09-04` and earlier beta headers.

    - `"unrestricted"`

    - `"pending"`

    - `"restricted"`

    - `"banned"`

  - `external_user_details: BetaUserProfileExternalUserDetails`

    Details about the entity this profile represents, as the platform states them; not verified by Anthropic. Every field is present, `null` until the platform supplies a value. Absent under the legacy `user-profiles-2026-03-24` and `user-profiles-2026-08-18` beta headers, which serve `reference_id` as the top-level `external_id` and, under `user-profiles-2026-08-18`, `onboarded_at` as `external_user_onboarded_at`.

    - `account_status: "active" or "suspended" or "blocked" or null`

      The status of the entity's account on the platform: `active`, `suspended` or `blocked`. `null` until the platform supplies one.

      - `"active"`

        The platform has neither restricted nor barred the account of the entity that the user profile represents.

      - `"suspended"`

        The platform has restricted the account of the entity that the user profile represents and may restore it.

      - `"blocked"`

        The platform has barred the account of the entity that the user profile represents.

    - `country: string or null`

      The country the platform associates with the entity, as an ISO 3166-1 alpha-2 code. `null` until the platform supplies one.

    - `email_hash: string or null`

      The platform-computed hash of the entity's email address. `null` until the platform supplies one.

    - `entity_type: "individual" or "business" or "non_profit" or "government" or null`

      What kind of entity the profile represents: `individual`, `business`, `non_profit` or `government`. `null` until the platform supplies one.

      - `"individual"`

      - `"business"`

      - `"non_profit"`

      - `"government"`

    - `name_hash: string or null`

      The platform-computed hash of the entity's name. `null` until the platform supplies one.

    - `onboarded_at: string or null`

      When the entity opened its account with the platform, as stated by the platform, in RFC 3339 format (UTC). `null` until the platform supplies one.

      format: date-time

    - `reference_id: string or null`

      The platform's own reference for the entity. `null` until the platform supplies one.

  - `metadata: map[string]`

    Arbitrary key-value metadata. Maximum 16 pairs, keys up to 64 chars, values up to 512 chars.

  - `name: string or null`

    Real-world name of the entity this profile represents (company or individual). For a company the platform resells Claude access to (`access_type` `passthrough`) this is that company's name. `null` until the platform supplies one.

  - `policy_attestations: map[BetaUserProfilePolicyAttestation]`

    Policy attestations recorded on this profile, keyed by attestation key (for example `efs_edc_20261119`). Each value says how the platform established the attestation. Send the `platform-efs-attestation-2026-11-05` beta header to read these; without that header this can be `{}` whatever the profile holds.

    - `BetaUserProfilePolicyAttestationListMatch object`

      The platform found the end customer in a version of the attestation key's eligibility list.

      - `type: "list"`

      - `eligibility_list_id: string`

        ID of the version of the attestation key's eligibility list in which the platform found the end customer, prefixed `elst_`.

    - `BetaUserProfilePolicyAttestationDefinition object`

      The platform itself applied the definition in the attestation key's policy. Only platforms that Anthropic has approved to apply the definition themselves may use this type. Others use `list`.

      - `type: "policy"`

    - `BetaUserProfilePolicyAttestationUnspecified object`

      The attestation was recorded without saying how it was established.

      - `type: "unspecified"`

  - `programs: BetaUserProfilePrograms`

    The profile's standing in each Anthropic program, such as the Cyber Verification Program. Present when the request sends no user-profiles beta header; absent under the `user-profiles-2026-09-04` and earlier beta headers, which serve `trust_grants` instead.

    - `cyber: BetaUserProfileCyberProgram or null`

      The profile's standing in the Cyber Verification Program. `null` when the profile has no status in it. Only retrieving the profile gives the full answer: a list or update response can show `null`, or a status other than `active`, for a profile that reads `active` when retrieved.

      - `requirements: BetaUserProfileCyberRequirements or null`

        What a request that names the profile must allow to get the relaxed safeguards of every `active` tier. `null` when no tier is `active`, and wherever `tiers` is `{}`.

        - `data_retention: boolean`

          Whether Anthropic must be able to retain the request's inference data.

        - `human_review: boolean`

          Whether Anthropic personnel must be allowed to review the data retained from the request.

      - `status: BetaUserProfileProgramStatus`

        `active` when at least one tier is `active`, or when the profile has the program's access to earlier models. That access is not a tier: a profile that has it alone reads `active` with every tier `inactive`, or with `tiers` `{}` on a response that does not report tiers. When nothing is `active`, `pending` means that an application or enrollment is under review, or that what Anthropic approved does not yet apply to this profile, and `rejected` means that the application or enrollment was declined.

        - `"active"`

          The profile is in the program.

        - `"pending"`

          The profile is not in the program yet, and something is still awaited.

        - `"rejected"`

          The profile is not in the program and nothing is awaited: Anthropic has declined, or has withdrawn an earlier approval.

      - `tiers: map[BetaUserProfileCyberTier]`

        The program's tiers, keyed by tier: `a` (Specialized Access), `b` (Red Team Access) and `c` (Defense Access). A response reports either every tier or none. When it reports them, as retrieving the profile normally does, every tier has a key, whether or not it applies to the profile. When it does not, as in the list of user profiles, `tiers` is `{}`, which does not mean that the tiers are inactive. No tier implies another, so read the tier you need. Anthropic may add tiers; ignore a key you do not recognize.

        - `status: "active" or "inactive"`

          `active` when the tier applies to the profile, otherwise `inactive`. The response does not say why a tier is `inactive`: it can be in review, declined, withdrawn, never applied for, or approved but not applied to this profile.

          - `"active"`

          - `"inactive"`

    - `efs: BetaUserProfileEfsProgram or null`

      The profile's standing in Enterprise Frontier Safeguards. `null` unless the platform's attestation for the program is in place on this profile, or the entity it represents has applied to the program. A list of user profiles does not report this program: there it reads `null` for every profile, so retrieve the profile to read it.

      - `features: map[BetaUserProfileEfsFeature]`

        The program's features, keyed by feature: `data_retention_exemption` (use of models that normally require data retention, without the data being retained), `cmek` (customer-managed encryption keys) and `storage` (customer-owned storage). Every feature that the caller's organization may read has a key, whether or not it is approved; a missing key does not mean that the feature is inactive. Anthropic may add features; ignore a key you do not recognize.

        - `status: "active" or "inactive"`

          `active` when Anthropic has approved the entity the profile represents to use the feature, otherwise `inactive`. `active` does not mean that the feature is set up or switched on, which is a separate step.

          - `"active"`

          - `"inactive"`

      - `status: BetaUserProfileProgramStatus`

        Anthropic's decision on the entity the profile represents: `pending` while it is awaited, `active` once Anthropic has approved the entity for the program, or `rejected` once Anthropic has declined or has removed the entity from the program. `active` does not mean that any one feature is approved: read the feature you need in `features`.

  - `updated_at: string`

    When this user profile was last modified, in RFC 3339 format. It normally also updates shortly after Anthropic gives the profile an approval or withdraws one. Other changes to the statuses that Anthropic reports do not always update it, so read the status itself rather than watching this timestamp.

    format: date-time

- `next_page: string or null`

  Cursor for the next page, or `null` when there are no more results.

## Example

```bash
curl https://api.anthropic.com/v1/user_profiles \
    -H 'anthropic-version: 2026-10-21' \
    -H "Authorization: Bearer $ANTHROPIC_API_KEY"
```

### Response (200)

```json
{
  "data": [
    {
      "id": "uprof_011CZkZCu8hGbp5mYRQgUmz9",
      "access_type": "application",
      "created_at": "2026-03-15T10:00:00Z",
      "enforcement_actions": [],
      "enforcement_status": "unrestricted",
      "external_user_details": {
        "account_status": "active",
        "country": "US",
        "email_hash": null,
        "entity_type": "business",
        "name_hash": null,
        "onboarded_at": "2024-11-02T08:15:00Z",
        "reference_id": "user_12345"
      },
      "metadata": {},
      "name": "Example User",
      "policy_attestations": {},
      "programs": {
        "cyber": {
          "requirements": null,
          "status": "active",
          "tiers": {}
        },
        "efs": null
      },
      "type": "user_profile",
      "updated_at": "2026-03-15T10:00:00Z"
    }
  ],
  "next_page": "page_MjAyNS0wNS0xNFQwMDowMDowMFo="
}
```

## Example (Claude Platform on AWS)

```bash
curl https://aws-external-anthropic.$AWS_REGION.api.aws/v1/user_profiles \
    -H 'anthropic-version: 2026-10-21' \
    --aws-sigv4 "aws:amz:$AWS_REGION:aws-external-anthropic" \
    --user "$AWS_ACCESS_KEY_ID:$AWS_SECRET_ACCESS_KEY" \
    -H "x-amz-security-token: $AWS_SESSION_TOKEN" \
    -H "anthropic-workspace-id: $ANTHROPIC_AWS_WORKSPACE_ID"
```

## Example (Google Cloud, Anthropic managed)

```bash
curl https://claude.googleapis.com/v1/projects/$ANTHROPIC_GOOGLE_CLOUD_PROJECT/locations/global/claudeOrganization/invoke/v1/user_profiles \
    -H 'anthropic-version: 2026-10-21' \
    -H "Authorization: Bearer $(gcloud auth application-default print-access-token)"
```