---
title: List Users
url: https://platform.claude.com/docs/en/api/beta/organization/users/list
---

# List Users

**GET** `/v1/organizations/users`

List the organization's members.

## Query parameters

- `after_id: optional string`

  ID of the object to use as a cursor for pagination. When provided, returns the page of results immediately after this object.

- `before_id: optional string`

  ID of the object to use as a cursor for pagination. When provided, returns the page of results immediately before this object.

- `email: optional string`

  Filter by user email.

  format: email

- `limit: optional number`

  Number of items to return per page.

  Defaults to `20`. Ranges from `1` to `1000`.

  default: 20, minimum: 1, maximum: 1000

- `"roles[]": optional array of string`

  Filter to items whose `role` equals one of the supplied values. Repeatable; values are OR'ed together.

  Accepted values depend on the organization type: Console and API organizations accept `user`, `developer`, `billing`, `admin`, and `claude_code_user`; Claude Enterprise organizations accept `user`, `owner`, `primary_owner`, `membership_admin`, and `managed`.

## Headers

- `"anthropic-version": optional string`

  The version of the Claude API you want to use.

  Read more about versioning and our version history [here](https://platform.claude.com/docs/en/api/versioning?sdk=http).

## Returns

- `data: array of BetaOrganizationUser`

  - `type: "user"`

    Object type.

    For Users, this is always `"user"`.

    default: user

  - `id: string`

    ID of the User.

  - `added_at: string`

    RFC 3339 datetime string indicating when the User joined the Organization.

    format: date-time

  - `email: string`

    Email of the User.

  - `name: string`

    Name of the User.

  - `role: BetaOrganizationRole`

    Organization role of the User.

    - `"admin"`

    - `"billing"`

    - `"claude_code_user"`

    - `"developer"`

    - `"managed"`

    - `"membership_admin"`

    - `"owner"`

    - `"primary_owner"`

    - `"user"`

- `first_id: string or null`

  First ID in the `data` list. Can be used as the `before_id` for the previous page.

- `has_more: boolean`

  Indicates if there are more results in the requested page direction.

- `last_id: string or null`

  Last ID in the `data` list. Can be used as the `after_id` for the next page.

## Example

```bash
curl https://api.anthropic.com/v1/organizations/users \
    -H 'anthropic-version: 2026-10-21' \
    -H "Authorization: Bearer $ANTHROPIC_API_KEY"
```

### Response (200)

```json
{
  "data": [
    {
      "id": "user_01WxYzAbCdEfGhJkMnPqRsTu",
      "added_at": "2024-10-30T23:58:27.427722Z",
      "email": "user@example.com",
      "name": "Jane Doe",
      "role": "admin",
      "type": "user"
    }
  ],
  "first_id": "first_id",
  "has_more": true,
  "last_id": "last_id"
}
```