---
title: List Vaults
url: https://platform.claude.com/docs/en/api/beta/vaults/list
---

# List Vaults

**GET** `/v1/vaults`

List Vaults

## Query parameters

- `include_archived: optional boolean`

  Whether to include archived vaults in the results. Defaults to `false`.

- `limit: optional number`

  Maximum number of vaults to return per page. Defaults to 20, maximum 100.

  format: int32, maximum: 100

- `page: optional string`

  The `next_page` value from a previous [List Vaults](https://platform.claude.com/docs/en/api/beta/vaults/list?sdk=http) response, to get the next page. Leave it out to get the first page.

## Headers

- `"anthropic-version": optional string`

  The version of the Claude API you want to use.

  Read more about versioning and our version history [here](https://platform.claude.com/docs/en/api/versioning?sdk=http).

- `"anthropic-beta": optional array of AnthropicBeta`

  This endpoint is in beta: requests must send `managed-agents-2026-04-01` in this header.

  - `string`

  - `"computer-use-2024-10-22"`

  - `"computer-use-2025-01-24"`

  - `"output-128k-2025-02-19"`

  - `"mcp-client-2025-04-04"`

  - `"mcp-client-2025-11-20"`

  - `"dev-full-thinking-2025-05-14"`

  - `"interleaved-thinking-2025-05-14"`

  - `"code-execution-2025-05-22"`

  - `"context-1m-2025-08-07"`

  - `"context-management-2025-06-27"`

  - `"model-context-window-exceeded-2025-08-26"`

  - `"fast-mode-2026-02-01"`

  - `"output-300k-2026-03-24"`

  - `"user-profiles-2026-03-24"`

  - `"user-profiles-2026-08-18"`

  - `"user-profiles-2026-09-04"`

  - `"advisor-tool-2026-03-01"`

  - `"managed-agents-2026-04-01"`

  - `"dreaming-2026-04-21"`

  - `"thinking-token-count-2026-05-13"`

  - `"server-side-fallback-2026-06-01"`

  - `"server-side-fallback-2026-07-01"`

  - `"fallback-credit-2026-06-01"`

  - `"fallback-credit-2026-07-01"`

  - `"agent-memory-2026-07-22"`

  - `"mid-conversation-tool-changes-2026-07-01"`

  - `"compact-2026-01-12"`

  - `"computer-use-2025-11-24"`

  - `"mcp-tunnels-2026-06-22"`

  - `"structured-outputs-2025-11-13"`

  - `"task-budgets-2026-03-13"`

  - `"thinking-display-updates-2026-08-18"`

  - `"mid-conversation-output-config-2026-07-01"`

  - `"thinking-binding-controls-2026-08-01"`

  - `"mid-conversation-system-clear-at-2026-08-21"`

  - `"compact-2026-09-04"`

  - `"inline-tools-2026-09-15"`

  - `"mcp-client-2026-09-15"`

  - `"ce-plugins-2026-09-01"`

  - `"spend-limit-reads-2026-09-26"`

  - `"telemetry-destinations-2026-08-11"`

  - `"webhooks-2026-10-07"`

  - `"admin-user-sign-out-2026-10-08"`

  - `"message-threads-2026-08-12"`

  - `"analytics-usage-cost-2026-08-24"`

  - `"experimental-claude-tag-2026-10-21"`

  - `"admin-ip-allowlist-2026-10-22"`

  - `"ce-claude-code-managed-settings-2026-10-06"`

  - `"ce-connectors-2026-09-16"`

  - `"ce-project-tags-2026-10-09"`

  - `"efs-2026-10-01"`

  - `"google-managed-data-controls-2026-09-01"`

  - `"mcp-client-2026-11-21"`

  - `"platform-efs-attestation-2026-11-05"`

  - `"resumption-2026-10-08"`

  - `"thinking-display-titles-2026-12-01"`

  - `"user-profiles-billing-2026-10-01"`

- `"anthropic-workspace-id": optional string`

  Optional header to select the Workspace for this request. The value is a Workspace ID (for example, `wrkspc_011CZkZaBF1tNoB5wlCeusgy`).

  Only needed for credentials that can act on more than one Workspace. A credential that belongs to a specific Workspace may omit it; if sent, it must match that Workspace.

## Returns

- `data: optional array of BetaManagedAgentsVault`

  The vaults on this page, newest first.

  - `type: "vault"`

  - `id: string`

    The unique ID of the vault (`vlt_...`).

  - `archived_at: string or null`

    When the vault was archived. Null if not archived.

    format: date-time

  - `created_at: string`

    A timestamp in RFC 3339 format

    format: date-time

  - `display_name: string`

    Human-readable name for the vault.

  - `metadata: map[string]`

    Arbitrary key-value metadata attached to the vault.

  - `updated_at: string`

    A timestamp in RFC 3339 format

    format: date-time

- `next_page: optional string or null`

  Pagination token for the next page, or null if no more results.

## Example

```bash
curl https://api.anthropic.com/v1/vaults \
    -H 'anthropic-version: 2026-10-21' \
    -H 'anthropic-beta: managed-agents-2026-04-01' \
    -H "Authorization: Bearer $ANTHROPIC_API_KEY"
```

### Response (200)

```json
{
  "data": [
    {
      "id": "vlt_011CZkZDLs7fYzm1hXNPeRjv",
      "archived_at": null,
      "created_at": "2026-03-15T10:00:00Z",
      "display_name": "Example vault",
      "metadata": {
        "environment": "production"
      },
      "type": "vault",
      "updated_at": "2026-03-15T10:00:00Z"
    }
  ],
  "next_page": "page_MjAyNS0wNS0xNFQwMDowMDowMFo="
}
```

## Example (Claude Platform on AWS)

```bash
curl https://aws-external-anthropic.$AWS_REGION.api.aws/v1/vaults \
    -H 'anthropic-version: 2026-10-21' \
    -H 'anthropic-beta: managed-agents-2026-04-01' \
    --aws-sigv4 "aws:amz:$AWS_REGION:aws-external-anthropic" \
    --user "$AWS_ACCESS_KEY_ID:$AWS_SECRET_ACCESS_KEY" \
    -H "x-amz-security-token: $AWS_SESSION_TOKEN" \
    -H "anthropic-workspace-id: $ANTHROPIC_AWS_WORKSPACE_ID"
```

## Example (Google Cloud, Anthropic managed)

```bash
curl https://claude.googleapis.com/v1/projects/$ANTHROPIC_GOOGLE_CLOUD_PROJECT/locations/global/workspaces/$ANTHROPIC_GOOGLE_CLOUD_WORKSPACE_ID/invoke/v1/vaults \
    -H 'anthropic-version: 2026-10-21' \
    -H 'anthropic-beta: managed-agents-2026-04-01' \
    -H "Authorization: Bearer $(gcloud auth application-default print-access-token)"
```