---
title: List Work Items
url: https://platform.claude.com/docs/en/api/beta/environments/work/list
---

# List Work Items

**GET** `/v1/environments/{environment_id}/work`

List work items in an environment.

This endpoint accepts the environment key as a bearer token. It rejects a Claude API key. On [Claude Platform on AWS](https://platform.claude.com/docs/en/build-with-claude/claude-platform-on-aws?sdk=http) or [Claude Models on Google Cloud (Anthropic managed)](https://platform.claude.com/docs/en/build-with-claude/claude-models-on-google-cloud/anthropic-managed?sdk=http), use that platform's credentials instead.

## Path parameters

- `environment_id: string`

## Query parameters

- `limit: optional number`

  Maximum number of work items to return

  default: 20, minimum: 1, maximum: 1000

- `page: optional string`

  Opaque cursor from previous response for pagination

## Headers

- `"anthropic-version": optional string`

  The version of the Claude API you want to use.

  Read more about versioning and our version history [here](https://platform.claude.com/docs/en/api/versioning?sdk=http).

- `"anthropic-beta": optional array of AnthropicBeta`

  Optional header to specify the beta version(s) you want to use.

  - `string`

  - `"computer-use-2024-10-22"`

  - `"computer-use-2025-01-24"`

  - `"output-128k-2025-02-19"`

  - `"mcp-client-2025-04-04"`

  - `"mcp-client-2025-11-20"`

  - `"dev-full-thinking-2025-05-14"`

  - `"interleaved-thinking-2025-05-14"`

  - `"code-execution-2025-05-22"`

  - `"context-1m-2025-08-07"`

  - `"context-management-2025-06-27"`

  - `"model-context-window-exceeded-2025-08-26"`

  - `"fast-mode-2026-02-01"`

  - `"output-300k-2026-03-24"`

  - `"user-profiles-2026-03-24"`

  - `"user-profiles-2026-08-18"`

  - `"user-profiles-2026-09-04"`

  - `"advisor-tool-2026-03-01"`

  - `"managed-agents-2026-04-01"`

  - `"dreaming-2026-04-21"`

  - `"thinking-token-count-2026-05-13"`

  - `"server-side-fallback-2026-06-01"`

  - `"server-side-fallback-2026-07-01"`

  - `"fallback-credit-2026-06-01"`

  - `"fallback-credit-2026-07-01"`

  - `"agent-memory-2026-07-22"`

  - `"mid-conversation-tool-changes-2026-07-01"`

  - `"compact-2026-01-12"`

  - `"computer-use-2025-11-24"`

  - `"mcp-tunnels-2026-06-22"`

  - `"structured-outputs-2025-11-13"`

  - `"task-budgets-2026-03-13"`

  - `"thinking-display-updates-2026-08-18"`

  - `"mid-conversation-output-config-2026-07-01"`

  - `"thinking-binding-controls-2026-08-01"`

  - `"mid-conversation-system-clear-at-2026-08-21"`

  - `"compact-2026-09-04"`

  - `"inline-tools-2026-09-15"`

  - `"mcp-client-2026-09-15"`

  - `"ce-plugins-2026-09-01"`

  - `"spend-limit-reads-2026-09-26"`

  - `"telemetry-destinations-2026-08-11"`

  - `"webhooks-2026-10-07"`

  - `"admin-user-sign-out-2026-10-08"`

  - `"message-threads-2026-08-12"`

  - `"analytics-usage-cost-2026-08-24"`

  - `"experimental-claude-tag-2026-10-21"`

  - `"admin-ip-allowlist-2026-10-22"`

  - `"ce-claude-code-managed-settings-2026-10-06"`

  - `"ce-connectors-2026-09-16"`

  - `"ce-project-tags-2026-10-09"`

  - `"efs-2026-10-01"`

  - `"google-managed-data-controls-2026-09-01"`

  - `"mcp-client-2026-11-21"`

  - `"platform-efs-attestation-2026-11-05"`

  - `"resumption-2026-10-08"`

  - `"thinking-display-titles-2026-12-01"`

  - `"user-profiles-billing-2026-10-01"`

## Returns

- `BetaSelfHostedWorkListResponse object`

  Response when listing work items with cursor-based pagination.

  - `data: array of BetaSelfHostedWork`

    List of work items

    - `type: "work"`

      The type of object (always 'work')

      default: work

    - `id: string`

      Work identifier (e.g., 'work_...')

    - `acknowledged_at: string or null`

      RFC 3339 timestamp when the work item was acknowledged and assigned to a self-hosted sandbox

    - `created_at: string`

      RFC 3339 timestamp when work was created

    - `data: BetaSessionWorkData`

      The actual work to be performed

      - `type: "session"`

        Type of work data

      - `id: string`

        Session identifier (e.g., 'session_...')

    - `environment_id: string`

      Environment identifier this work belongs to (e.g., `env_...`)

    - `latest_heartbeat_at: string or null`

      RFC 3339 timestamp of the most recent heartbeat

    - `metadata: map[string]`

      User-provided metadata key-value pairs associated with this work item

    - `secret: string or null`

      Credential payload used by the environment worker to execute this work item. May be populated when polling for work; null on all other retrieval paths.

    - `started_at: string or null`

      RFC 3339 timestamp when work execution started

    - `state: "queued" or "starting" or "active" or 2 more`

      Current state of the work item

      - `"queued"`

      - `"starting"`

      - `"active"`

      - `"stopping"`

      - `"stopped"`

    - `stop_requested_at: string or null`

      RFC 3339 timestamp when stop was requested

    - `stopped_at: string or null`

      RFC 3339 timestamp when work execution stopped

  - `next_page: string or null`

    Opaque cursor for fetching the next page of results

## Example

```bash
curl https://api.anthropic.com/v1/environments/$ENVIRONMENT_ID/work \
    -H 'anthropic-version: 2026-10-21' \
    -H 'anthropic-beta: managed-agents-2026-04-01' \
    -H "Authorization: Bearer $ANTHROPIC_API_KEY"
```

### Response (200)

```json
{
  "data": [
    {
      "id": "id",
      "acknowledged_at": "acknowledged_at",
      "created_at": "created_at",
      "data": {
        "id": "id",
        "type": "session"
      },
      "environment_id": "environment_id",
      "latest_heartbeat_at": "latest_heartbeat_at",
      "metadata": {
        "foo": "string"
      },
      "secret": "secret",
      "started_at": "started_at",
      "state": "queued",
      "stop_requested_at": "stop_requested_at",
      "stopped_at": "stopped_at",
      "type": "work"
    }
  ],
  "next_page": "next_page"
}
```

## Example (Claude Platform on AWS)

```bash
curl https://aws-external-anthropic.$AWS_REGION.api.aws/v1/environments/$ENVIRONMENT_ID/work \
    -H 'anthropic-version: 2026-10-21' \
    -H 'anthropic-beta: managed-agents-2026-04-01' \
    --aws-sigv4 "aws:amz:$AWS_REGION:aws-external-anthropic" \
    --user "$AWS_ACCESS_KEY_ID:$AWS_SECRET_ACCESS_KEY" \
    -H "x-amz-security-token: $AWS_SESSION_TOKEN" \
    -H "anthropic-workspace-id: $ANTHROPIC_AWS_WORKSPACE_ID"
```

## Example (Google Cloud, Anthropic managed)

```bash
curl https://claude.googleapis.com/v1/projects/$ANTHROPIC_GOOGLE_CLOUD_PROJECT/locations/global/workspaces/$ANTHROPIC_GOOGLE_CLOUD_WORKSPACE_ID/invoke/v1/environments/$ENVIRONMENT_ID/work \
    -H 'anthropic-version: 2026-10-21' \
    -H 'anthropic-beta: managed-agents-2026-04-01' \
    -H "Authorization: Bearer $(gcloud auth application-default print-access-token)"
```