---
title: List Workspace Members
url: https://platform.claude.com/docs/en/api/beta/organization/workspaces/members/list
---

# List Workspace Members

**GET** `/v1/organizations/workspaces/{workspace_id}/members`

List Workspace Members

## Path parameters

- `workspace_id: string`

  ID of the Workspace.

## Query parameters

- `after_id: optional string`

  ID of the object to use as a cursor for pagination. When provided, returns the page of results immediately after this object.

- `before_id: optional string`

  ID of the object to use as a cursor for pagination. When provided, returns the page of results immediately before this object.

- `limit: optional number`

  Number of items to return per page.

  Defaults to `20`. Ranges from `1` to `1000`.

  default: 20, minimum: 1, maximum: 1000

## Headers

- `"anthropic-version": optional string`

  The version of the Claude API you want to use.

  Read more about versioning and our version history [here](https://platform.claude.com/docs/en/api/versioning?sdk=http).

## Returns

- `data: array of BetaWorkspaceMember`

  - `type: "workspace_member"`

    Object type.

    For Workspace Members, this is always `"workspace_member"`.

    default: workspace_member

  - `user_id: string`

    ID of the User.

  - `workspace_id: string`

    ID of the Workspace.

  - `workspace_role: BetaWorkspaceRole`

    Role of the Workspace Member.

    - `"workspace_admin"`

    - `"workspace_billing"`

    - `"workspace_developer"`

    - `"workspace_restricted_developer"`

    - `"workspace_user"`

- `first_id: string or null`

  First ID in the `data` list. Can be used as the `before_id` for the previous page.

- `has_more: boolean`

  Indicates if there are more results in the requested page direction.

- `last_id: string or null`

  Last ID in the `data` list. Can be used as the `after_id` for the next page.

## Example

```bash
curl https://api.anthropic.com/v1/organizations/workspaces/$WORKSPACE_ID/members \
    -H 'anthropic-version: 2026-10-21' \
    -H "Authorization: Bearer $ANTHROPIC_API_KEY"
```

### Response (200)

```json
{
  "data": [
    {
      "type": "workspace_member",
      "user_id": "user_01WxYzAbCdEfGhJkMnPqRsTu",
      "workspace_id": "wrkspc_01AbCdEfGhJkLmNpQrStUvWx",
      "workspace_role": "workspace_admin"
    }
  ],
  "first_id": "first_id",
  "has_more": true,
  "last_id": "last_id"
}
```