---
title: List Workspace Rate Limits
url: https://platform.claude.com/docs/en/api/beta/organization/workspaces/rate_limits/list
---

# List Workspace Rate Limits

**GET** `/v1/organizations/workspaces/{workspace_id}/rate_limits`

List a workspace's rate limits.

By default, returns only the groups and limiter types that have a
workspace-level override. With `include_inherited=true`, returns every
group with organization-level limits the workspace can see, listing for
each the values it inherits from the organization as well as its own
overrides. Each value's `source` says which it is.

When `limit` is omitted, every matching entry is returned in a single
page; when `limit` truncates the result, follow `next_page` to fetch
the remaining entries.

## Path parameters

- `workspace_id: string`

  The ID of the workspace.

## Query parameters

- `group_type: optional "batch" or "files" or "model_group" or 3 more`

  Filter by group type.

  - `"batch"`

  - `"files"`

  - `"model_group"`

  - `"skills"`

  - `"token_count"`

  - `"web_search"`

- `include_inherited: optional boolean`

  Also list the limiter values the workspace inherits from the organization, including groups with no workspace-level override.

  default: false

- `limit: optional number`

  Maximum number of items to return per page. Ranges from `1` to `1000`.

  When omitted, every remaining entry is returned in a single page and `next_page` is `null`.

  minimum: 1, maximum: 1000

- `page: optional string`

  Opaque cursor from a previous response's `next_page`.

## Headers

- `"anthropic-version": optional string`

  The version of the Claude API you want to use.

  Read more about versioning and our version history [here](https://platform.claude.com/docs/en/api/versioning?sdk=http).

## Returns

- `data: array of BetaWorkspaceRateLimit`

  Rate-limit entries for the workspace: one per group with at least one override, or, with `include_inherited` set to `true`, one per group the workspace can see that has organization-level limits.

  - `type: "workspace_rate_limit"`

    Object type. Always `workspace_rate_limit` for workspace rate-limit entries.

    default: workspace_rate_limit

  - `group: BetaOrganizationRateLimitModelGroup or BetaOrganizationRateLimitBatchGroup or BetaOrganizationRateLimitTokenCountGroup or 3 more`

    The rate-limit group this entry's limits apply to.

    - `BetaOrganizationRateLimitModelGroup object`

      - `type: "model_group"`

        Always `model_group`: a family of models.

        default: model_group

      - `id: string`

        Opaque identifier of the rate-limit group (for example, `rlg_01VPTCmyiu5ZLsWkcxYG2pY8`). It is the same in every organization and never changes, unlike the entry's own identifier, which differs per organization.

      - `display_name: string`

        Human-readable name of the model group (for example, `Claude Sonnet 4.x`). For display only; it may change.

    - `BetaOrganizationRateLimitBatchGroup object`

      - `type: "batch"`

        Always `batch`: the Message Batches API.

        default: batch

      - `id: string`

        Opaque identifier of the rate-limit group (for example, `rlg_01VPTCmyiu5ZLsWkcxYG2pY8`). It is the same in every organization and never changes, unlike the entry's own identifier, which differs per organization.

    - `BetaOrganizationRateLimitTokenCountGroup object`

      - `type: "token_count"`

        Always `token_count`: the Token Count API.

        default: token_count

      - `id: string`

        Opaque identifier of the rate-limit group (for example, `rlg_01VPTCmyiu5ZLsWkcxYG2pY8`). It is the same in every organization and never changes, unlike the entry's own identifier, which differs per organization.

    - `BetaOrganizationRateLimitFilesGroup object`

      - `type: "files"`

        Always `files`: the Files API.

        default: files

      - `id: string`

        Opaque identifier of the rate-limit group (for example, `rlg_01VPTCmyiu5ZLsWkcxYG2pY8`). It is the same in every organization and never changes, unlike the entry's own identifier, which differs per organization.

    - `BetaOrganizationRateLimitSkillsGroup object`

      - `type: "skills"`

        Always `skills`: the Skills API.

        default: skills

      - `id: string`

        Opaque identifier of the rate-limit group (for example, `rlg_01VPTCmyiu5ZLsWkcxYG2pY8`). It is the same in every organization and never changes, unlike the entry's own identifier, which differs per organization.

    - `BetaOrganizationRateLimitWebSearchGroup object`

      - `type: "web_search"`

        Always `web_search`: the Messages API web search tool.

        default: web_search

      - `id: string`

        Opaque identifier of the rate-limit group (for example, `rlg_01VPTCmyiu5ZLsWkcxYG2pY8`). It is the same in every organization and never changes, unlike the entry's own identifier, which differs per organization.

  - `limits: array of BetaWorkspaceRateLimitValue`

    The workspace's limiter values for this group. By default only the limiter types with a workspace-level override are listed. With `include_inherited` set to `true`, the limiter types the workspace inherits from the organization are listed too, each marked by `source`.

    - `type: string`

      The limiter type (for example, `requests_per_minute` or `input_tokens_per_minute_cache_aware`).

    - `org_limit: number or null`

      The organization-level value for the same limiter type, for reference. `null` when the organization has no limit configured for this limiter type.

    - `source: BetaWorkspaceRateLimitWorkspaceSource or BetaWorkspaceRateLimitOrganizationSource`

      Where `value` comes from. `organization` values are listed only when `include_inherited` is `true`, and then `value` equals `org_limit`.

      - `BetaWorkspaceRateLimitWorkspaceSource object`

        - `type: "workspace"`

          Always `workspace`: a workspace-level override is stored.

          default: workspace

      - `BetaWorkspaceRateLimitOrganizationSource object`

        - `type: "organization"`

          Always `organization`: no workspace-level override is stored, so the organization's value applies.

          default: organization

    - `value: number`

      The workspace's value for this limiter type: the workspace-level override when `source.type` is `workspace`, otherwise the organization's value.

  - `models: array of string or null`

    Model names this entry's limits apply to, including aliases. `null` when `group.type` is not `"model_group"`. The list covers the models this workspace has access to, so it can differ between workspaces.

  - `rate_limit_id: string`

    The `id` of the organization's RateLimit entry this entry applies to.

  - `workspace_id: string`

    ID of the Workspace this entry applies to.

- `next_page: string or null`

  Opaque cursor for the next page of results, or `null` when no entries remain beyond this response.

## Example

```bash
curl https://api.anthropic.com/v1/organizations/workspaces/$WORKSPACE_ID/rate_limits \
    -H 'anthropic-version: 2026-10-21' \
    -H "Authorization: Bearer $ANTHROPIC_API_KEY"
```

### Response (200)

```json
{
  "data": [
    {
      "group": {
        "id": "id",
        "display_name": "display_name",
        "type": "model_group"
      },
      "limits": [
        {
          "org_limit": 0,
          "source": {
            "type": "workspace"
          },
          "type": "type",
          "value": 0
        }
      ],
      "models": [
        "string"
      ],
      "rate_limit_id": "rate_limit_id",
      "type": "workspace_rate_limit",
      "workspace_id": "workspace_id"
    }
  ],
  "next_page": "next_page"
}
```

## Example (Claude Platform on AWS)

```bash
curl https://aws-external-anthropic.$AWS_REGION.api.aws/v1/organizations/workspaces/$WORKSPACE_ID/rate_limits \
    -H 'anthropic-version: 2026-10-21' \
    --aws-sigv4 "aws:amz:$AWS_REGION:aws-external-anthropic" \
    --user "$AWS_ACCESS_KEY_ID:$AWS_SECRET_ACCESS_KEY" \
    -H "x-amz-security-token: $AWS_SESSION_TOKEN" \
    -H "anthropic-workspace-id: $ANTHROPIC_AWS_WORKSPACE_ID"
```

## Example (Google Cloud, Anthropic managed)

```bash
curl https://claude.googleapis.com/v1/projects/$ANTHROPIC_GOOGLE_CLOUD_PROJECT/locations/global/claudeOrganization/invoke/v1/organizations/workspaces/$WORKSPACE_ID/rate_limits \
    -H 'anthropic-version: 2026-10-21' \
    -H "Authorization: Bearer $(gcloud auth application-default print-access-token)"
```