---
title: List Workspaces
url: https://platform.claude.com/docs/en/api/beta/organization/workspaces/list
---

# List Workspaces

**GET** `/v1/organizations/workspaces`

List Workspaces

## Query parameters

- `after_id: optional string`

  ID of the object to use as a cursor for pagination. When provided, returns the page of results immediately after this object.

- `before_id: optional string`

  ID of the object to use as a cursor for pagination. When provided, returns the page of results immediately before this object.

- `"ids[]": optional array of string`

  Only the Workspaces with these IDs, at most 100. `include_archived` and `include_default` still apply, and IDs of Workspaces the caller can't list are left out.

- `include_archived: optional boolean`

  Whether to include Workspaces that have been archived in the response

  default: false

- `include_default: optional boolean`

  Whether to include the organization's default Workspace in the response

  default: false

- `limit: optional number`

  Number of items to return per page.

  Defaults to `20`. Ranges from `1` to `1000`.

  default: 20, minimum: 1, maximum: 1000

- `"user_profile_ids[]": optional array of string`

  Only the Workspaces with one of these user profiles (`uprof_...`) attached. At most 10 IDs. `before_id` isn't accepted with this filter; page forward with `after_id`.

  maxItems: 10

## Headers

- `"anthropic-version": optional string`

  The version of the Claude API you want to use.

  Read more about versioning and our version history [here](https://platform.claude.com/docs/en/api/versioning?sdk=http).

- `"anthropic-beta": optional array of AnthropicBeta`

  Optional. Send `efs-2026-10-01` in this header to use this endpoint's beta features: additional parameters, accepted values and response fields.

  - `string`

  - `"computer-use-2024-10-22"`

  - `"computer-use-2025-01-24"`

  - `"output-128k-2025-02-19"`

  - `"mcp-client-2025-04-04"`

  - `"mcp-client-2025-11-20"`

  - `"dev-full-thinking-2025-05-14"`

  - `"interleaved-thinking-2025-05-14"`

  - `"code-execution-2025-05-22"`

  - `"context-1m-2025-08-07"`

  - `"context-management-2025-06-27"`

  - `"model-context-window-exceeded-2025-08-26"`

  - `"fast-mode-2026-02-01"`

  - `"output-300k-2026-03-24"`

  - `"user-profiles-2026-03-24"`

  - `"user-profiles-2026-08-18"`

  - `"user-profiles-2026-09-04"`

  - `"advisor-tool-2026-03-01"`

  - `"managed-agents-2026-04-01"`

  - `"dreaming-2026-04-21"`

  - `"thinking-token-count-2026-05-13"`

  - `"server-side-fallback-2026-06-01"`

  - `"server-side-fallback-2026-07-01"`

  - `"fallback-credit-2026-06-01"`

  - `"fallback-credit-2026-07-01"`

  - `"agent-memory-2026-07-22"`

  - `"mid-conversation-tool-changes-2026-07-01"`

  - `"compact-2026-01-12"`

  - `"computer-use-2025-11-24"`

  - `"mcp-tunnels-2026-06-22"`

  - `"structured-outputs-2025-11-13"`

  - `"task-budgets-2026-03-13"`

  - `"thinking-display-updates-2026-08-18"`

  - `"mid-conversation-output-config-2026-07-01"`

  - `"thinking-binding-controls-2026-08-01"`

  - `"mid-conversation-system-clear-at-2026-08-21"`

  - `"compact-2026-09-04"`

  - `"inline-tools-2026-09-15"`

  - `"mcp-client-2026-09-15"`

  - `"ce-plugins-2026-09-01"`

  - `"spend-limit-reads-2026-09-26"`

  - `"telemetry-destinations-2026-08-11"`

  - `"webhooks-2026-10-07"`

  - `"admin-user-sign-out-2026-10-08"`

  - `"message-threads-2026-08-12"`

  - `"analytics-usage-cost-2026-08-24"`

  - `"experimental-claude-tag-2026-10-21"`

  - `"admin-ip-allowlist-2026-10-22"`

  - `"ce-claude-code-managed-settings-2026-10-06"`

  - `"ce-connectors-2026-09-16"`

  - `"ce-project-tags-2026-10-09"`

  - `"efs-2026-10-01"`

  - `"google-managed-data-controls-2026-09-01"`

  - `"mcp-client-2026-11-21"`

  - `"platform-efs-attestation-2026-11-05"`

  - `"resumption-2026-10-08"`

  - `"thinking-display-titles-2026-12-01"`

  - `"user-profiles-billing-2026-10-01"`

## Returns

- `data: array of BetaWorkspace`

  - `type: "workspace"`

    Object type.

    For Workspaces, this is always `"workspace"`.

    default: workspace

  - `id: string`

    ID of the Workspace.

  - `archived_at: string or null`

    RFC 3339 datetime string indicating when the Workspace was archived, or `null` if the Workspace is not archived.

    format: date-time

  - `compartment_id: string`

    Identifier for this Workspace's encryption compartment. When you configure an
    AWS KMS customer-managed encryption key (CMEK) that isn't bound to a user
    profile, reference this value in your KMS key-policy condition so the key is
    scoped to this compartment. On GCP and Azure, Anthropic enforces the compartment
    binding automatically; you do not need to reference this value in your key
    configuration. See the CMEK integration guide for the required key
    configuration; unless your organization is on Claude Platform on AWS, it
    includes a separate value used during key validation. On Claude Platform on AWS
    there is no separate validation value: your organization's own key is validated
    against this Workspace's own value when it is attached, so if its key policy
    uses the compartment condition, add this value to it before attaching the key.

  - `created_at: string`

    RFC 3339 datetime string indicating when the Workspace was created.

    format: date-time

  - `data_residency: BetaDataResidency`

    Data residency configuration.

    - `allowed_inference_geos: array of BetaAllowedInferenceGeo or "unrestricted"`

      Permitted inference geo values. 'unrestricted' means all geos are allowed.

      - `Geos = array of BetaAllowedInferenceGeo`

        - `"global"`

        - `"us"`

      - `"unrestricted"`

    - `default_inference_geo: "global" or "us"`

      Default inference geo applied when requests omit the parameter.

      - `"global"`

      - `"us"`

    - `workspace_geo: "us"`

      Geographic region for workspace data storage. Immutable after creation.

  - `display_color: string`

    Hex color code representing the Workspace in the Anthropic Console.

  - `external_key_id: string or null`

    ID of the customer-managed encryption key (CMEK) configuration to use for this
    Workspace. Setting this field requires CMEK to be enabled for your
    organization. When set, data stored for this Workspace is encrypted with the
    referenced key. Create key configurations with the External Keys API. On
    Claude Platform on AWS the value for an AWS KMS key is the key's ARN, and your
    organization's own key must be a single-Region key in the same Region as the
    Workspace. If that key is outside the Workspace's AWS account, it can be attached
    only by updating an active Workspace. On that platform the key is validated
    against this Workspace when it is attached, so a key-policy problem is reported
    as an error on this request. This field is write-once: once a key is attached to
    a Workspace it cannot be detached or replaced. To rotate key material, rotate
    the underlying key on your cloud KMS; the `external_key_id` stays the same.

  - `name: string`

    Name of the Workspace.

  - `tags: map[string]`

    User-defined tags as string key-value pairs. Keys may not begin with `anthropic`.

  - `user_profile_id: string or null`

    ID of the user profile attached to the Workspace, or null if it has none. Every inference request through a Workspace that has a user profile must name that profile.

  - `inference_data_privacy: optional BetaInferenceDataPrivacy`

    Where the Workspace's retained inference data and transcript copies go, and whether Anthropic's human review applies. The API returns this object only if you send `efs-2026-10-01` in the `anthropic-beta` header. The object includes `safeguards_storage` even if your organization doesn't have External Storage enabled. Each of the object's other fields appears only if the corresponding feature is enabled.

    - `human_review: optional BetaAnthropicHumanReview`

      The Workspace's human review setting. Human review is off only while this is `disabled` and Anthropic's approval stands.

      - `type: "disabled" or "enabled"`

        - `"disabled"`

        - `"enabled"`

    - `safeguards_storage: optional BetaStorageMember`

      Where the data Anthropic's safeguards systems retain for the Workspace goes. `external` sends it to the External Storage that `external_storage_id` names. `internal` means no External Storage: it goes to Anthropic's storage or, on a cloud provider's platform, to that provider's storage. `none` means that the organization's zero data retention applies, even if External Storage is still attached. A recent change may not have taken effect yet.

      - `BetaInternalStorage object`

        No External Storage for this purpose.

        - `type: "internal"`

          default: internal

      - `BetaExternalStorageMember object`

        The organization's External Storage that `external_storage_id` names.

        - `type: "external"`

          default: external

        - `external_storage_id: string`

          The External Storage ID, which starts with `estrg_`. Through Claude Platform on AWS, storage whose `provider_config.type` is `aws` has its bucket ARN as its ID instead: `arn:<partition>:s3:::<bucket_name>`, where `<partition>` is the partition of the bucket's region.

      - `BetaNoStorage object`

        The organization's zero data retention applies. For `safeguards_storage` only.

        - `type: "none"`

          default: none

    - `transcripts_storage: optional BetaStorageMember`

      Where copies of the Workspace's transcripts and its cases (Anthropic's safety findings about those transcripts) go. `external` sends them to the External Storage that `external_storage_id` names. `internal` means no External Storage, so no copies are made. A recent change may not have taken effect yet.

- `first_id: string or null`

  First ID in the `data` list. Can be used as the `before_id` for the previous page.

- `has_more: boolean`

  Indicates if there are more results in the requested page direction.

- `last_id: string or null`

  Last ID in the `data` list. Can be used as the `after_id` for the next page.

## Example

```bash
curl https://api.anthropic.com/v1/organizations/workspaces \
    -H 'anthropic-version: 2026-10-21' \
    -H "Authorization: Bearer $ANTHROPIC_API_KEY"
```

### Response (200)

```json
{
  "data": [
    {
      "id": "wrkspc_01AbCdEfGhJkLmNpQrStUvWx",
      "archived_at": "2024-11-01T23:59:27.427722Z",
      "compartment_id": "f8a7b6c5-4d3e-4f1a-8b9c-0d1e2f3a4b5c",
      "created_at": "2024-10-30T23:58:27.427722Z",
      "data_residency": {
        "allowed_inference_geos": "unrestricted",
        "default_inference_geo": "global",
        "workspace_geo": "us"
      },
      "display_color": "#6C5BB9",
      "external_key_id": "ekey_01SDCCSbTxrXDpWc1phhtcfK",
      "name": "Workspace Name",
      "tags": {
        "env": "prod",
        "team": "platform"
      },
      "type": "workspace",
      "user_profile_id": "uprof_01SDCCSbTxrXDpWc1phhtcfK",
      "inference_data_privacy": {
        "human_review": {
          "type": "disabled"
        },
        "safeguards_storage": {
          "type": "internal"
        },
        "transcripts_storage": {
          "type": "internal"
        }
      }
    }
  ],
  "first_id": "first_id",
  "has_more": true,
  "last_id": "last_id"
}
```

## Example (Claude Platform on AWS)

```bash
curl https://aws-external-anthropic.$AWS_REGION.api.aws/v1/organizations/workspaces \
    -H 'anthropic-version: 2026-10-21' \
    --aws-sigv4 "aws:amz:$AWS_REGION:aws-external-anthropic" \
    --user "$AWS_ACCESS_KEY_ID:$AWS_SECRET_ACCESS_KEY" \
    -H "x-amz-security-token: $AWS_SESSION_TOKEN" \
    -H "anthropic-workspace-id: $ANTHROPIC_AWS_WORKSPACE_ID"
```

## Example (Google Cloud, Anthropic managed)

```bash
curl https://claude.googleapis.com/v1/projects/$ANTHROPIC_GOOGLE_CLOUD_PROJECT/locations/global/claudeOrganization/invoke/v1/organizations/workspaces \
    -H 'anthropic-version: 2026-10-21' \
    -H "Authorization: Bearer $(gcloud auth application-default print-access-token)"
```