---
title: List Workspaces For Service Account
url: https://platform.claude.com/docs/en/api/beta/organization/service_accounts/workspaces/list
---

# List Workspaces For Service Account

**GET** `/v1/organizations/service_accounts/{service_account_id}/workspaces`

**Requires an OAuth access token with the `org:admin` scope**, from `ant auth login --scope org:admin` or a workload identity federation rule; Admin API keys are not accepted. See [Manage WIF with the Admin API](https://platform.claude.com/docs/en/manage-claude/wif-admin-api?sdk=http).

List the workspaces a service account is a member of.

Each entry includes the service account's `workspace_role` in that
workspace. Use `limit` and the `next_page` cursor to paginate. When the
service account has no explicit default-workspace membership, the
implicit (`implicit: true`) membership is returned as the first entry on
the first page; with `limit=1` the first page may return up to 2 entries
(the implicit entry plus one explicit membership) so a pagination cursor
can be derived. Memberships are returned only while
the service account is active. Without a `page` cursor, an archived
service account returns an empty list. A `page` cursor that does not
match an active membership returns a 400 invalid-request error. A cursor
stops matching when the membership is removed, the workspace is deleted,
or the service account is archived. Restart pagination from the first
page to recover.

## Path parameters

- `service_account_id: string`

  ID of the service account.

## Query parameters

- `limit: optional number`

  Number of results per page.

  default: 20, minimum: 1, maximum: 100

- `page: optional string`

  Opaque cursor from a previous response's `next_page`.

## Headers

- `"anthropic-version": optional string`

  The version of the Claude API you want to use.

  Read more about versioning and our version history [here](https://platform.claude.com/docs/en/api/versioning?sdk=http).

- `"anthropic-beta": optional array of AnthropicBeta`

  Optional header to specify the beta version(s) you want to use.

  - `string`

  - `"computer-use-2024-10-22"`

  - `"computer-use-2025-01-24"`

  - `"output-128k-2025-02-19"`

  - `"mcp-client-2025-04-04"`

  - `"mcp-client-2025-11-20"`

  - `"dev-full-thinking-2025-05-14"`

  - `"interleaved-thinking-2025-05-14"`

  - `"code-execution-2025-05-22"`

  - `"context-1m-2025-08-07"`

  - `"context-management-2025-06-27"`

  - `"model-context-window-exceeded-2025-08-26"`

  - `"fast-mode-2026-02-01"`

  - `"output-300k-2026-03-24"`

  - `"user-profiles-2026-03-24"`

  - `"user-profiles-2026-08-18"`

  - `"user-profiles-2026-09-04"`

  - `"advisor-tool-2026-03-01"`

  - `"managed-agents-2026-04-01"`

  - `"dreaming-2026-04-21"`

  - `"thinking-token-count-2026-05-13"`

  - `"server-side-fallback-2026-06-01"`

  - `"server-side-fallback-2026-07-01"`

  - `"fallback-credit-2026-06-01"`

  - `"fallback-credit-2026-07-01"`

  - `"agent-memory-2026-07-22"`

  - `"mid-conversation-tool-changes-2026-07-01"`

  - `"compact-2026-01-12"`

  - `"computer-use-2025-11-24"`

  - `"mcp-tunnels-2026-06-22"`

  - `"structured-outputs-2025-11-13"`

  - `"task-budgets-2026-03-13"`

  - `"thinking-display-updates-2026-08-18"`

  - `"mid-conversation-output-config-2026-07-01"`

  - `"thinking-binding-controls-2026-08-01"`

  - `"mid-conversation-system-clear-at-2026-08-21"`

  - `"compact-2026-09-04"`

  - `"inline-tools-2026-09-15"`

  - `"mcp-client-2026-09-15"`

  - `"ce-plugins-2026-09-01"`

  - `"spend-limit-reads-2026-09-26"`

  - `"telemetry-destinations-2026-08-11"`

  - `"webhooks-2026-10-07"`

  - `"admin-user-sign-out-2026-10-08"`

  - `"message-threads-2026-08-12"`

  - `"analytics-usage-cost-2026-08-24"`

  - `"experimental-claude-tag-2026-10-21"`

  - `"admin-ip-allowlist-2026-10-22"`

  - `"ce-claude-code-managed-settings-2026-10-06"`

  - `"ce-connectors-2026-09-16"`

  - `"ce-project-tags-2026-10-09"`

  - `"efs-2026-10-01"`

  - `"google-managed-data-controls-2026-09-01"`

  - `"mcp-client-2026-11-21"`

  - `"platform-efs-attestation-2026-11-05"`

  - `"resumption-2026-10-08"`

  - `"thinking-display-titles-2026-12-01"`

  - `"user-profiles-billing-2026-10-01"`

## Returns

- `data: array of BetaServiceAccountWorkspaceMember`

  - `type: "service_account_workspace_member"`

    default: service_account_workspace_member

  - `created_by_actor_id: string or null`

    Tagged ID (`user_...`/`svac_...`) of the actor who created this membership.

  - `implicit: boolean or null`

    True when this is the implicit default-workspace membership every service account has when no explicit membership exists. Implicit memberships have role `workspace_user` and cannot be removed.

  - `service_account_id: string`

    Tagged service account ID (`svac_...`).

  - `workspace_id: string`

    Tagged workspace ID (`wrkspc_...`).

  - `workspace_role: BetaWorkspaceRole`

    Role of the service account in this workspace. Service accounts cannot hold the `workspace_billing` role.

    - `"workspace_admin"`

    - `"workspace_billing"`

    - `"workspace_developer"`

    - `"workspace_restricted_developer"`

    - `"workspace_user"`

- `next_page: string or null`

  Opaque cursor for the next page, or null if no more results.

## Example

```bash
curl https://api.anthropic.com/v1/organizations/service_accounts/$SERVICE_ACCOUNT_ID/workspaces \
    -H 'anthropic-version: 2026-10-21' \
    -H "Authorization: Bearer $ANTHROPIC_API_KEY"
```

### Response (200)

```json
{
  "data": [
    {
      "created_by_actor_id": "created_by_actor_id",
      "implicit": true,
      "service_account_id": "service_account_id",
      "type": "service_account_workspace_member",
      "workspace_id": "workspace_id",
      "workspace_role": "workspace_admin"
    }
  ],
  "next_page": "next_page"
}
```