---
title: Managed Settings
url: https://platform.claude.com/docs/en/api/beta/organization/claude_code/managed_settings
---

# Managed Settings

## Domain types

### Beta CMEK Feature Unsupported Error Details

- `BetaCMEKFeatureUnsupportedErrorDetails object`

  - `error_code: "cmek_feature_unsupported"`

### Beta RBAC Group Managed Settings Not Found Error Details

- `BetaRBACGroupManagedSettingsNotFoundErrorDetails object`

  - `error_code: "rbac_group_managed_settings_not_found"`

### Beta RBAC Group Order Limit Exceeded Error Details

- `BetaRBACGroupOrderLimitExceededErrorDetails object`

  - `error_code: "rbac_group_order_limit_exceeded"`

### Beta Settings Document Limit Exceeded Error Details

- `BetaSettingsDocumentLimitExceededErrorDetails object`

  - `error_code: "settings_document_limit_exceeded"`

### Beta Settings History Limit Exceeded Error Details

- `BetaSettingsHistoryLimitExceededErrorDetails object`

  - `error_code: "settings_history_limit_exceeded"`

## Errors

### cmek_feature_unsupported

HTTP status 400

- `error_code: "cmek_feature_unsupported"`

  This stored settings document currently cannot be read or replaced. Contact support, or, if you no longer need these settings, delete the group's settings or clear the default.

  - `details: BetaCMEKFeatureUnsupportedErrorDetails`

    - `error_code: "cmek_feature_unsupported"`

### rbac_group_order_limit_exceeded

HTTP status 400

- `error_code: "rbac_group_order_limit_exceeded"`

  The RBAC Group order already has the most groups allowed. Delete another group's settings first.

  - `details: BetaRBACGroupOrderLimitExceededErrorDetails`

    - `error_code: "rbac_group_order_limit_exceeded"`

### settings_document_limit_exceeded

HTTP status 400

- `error_code: "settings_document_limit_exceeded"`

  The organization has reached its limit of settings documents, counting unused ones. An owner can remove unused documents in claude.ai. Deleting a group's settings or clearing the default settings also frees a document, if nothing else uses it. None of these works once the organization has also reached its settings history limit.

  - `details: BetaSettingsDocumentLimitExceededErrorDetails`

    - `error_code: "settings_document_limit_exceeded"`

### settings_history_limit_exceeded

HTTP status 400

- `error_code: "settings_history_limit_exceeded"`

  The organization has reached its settings history limit, a cap on stored versions of its settings documents. Nothing in the API or claude.ai lowers the count, so contact support. Creating or deleting group settings, creating or clearing the default settings, and reordering are refused. Changing the mode still works, unless it would copy the organization settings into a new default.

  - `details: BetaSettingsHistoryLimitExceededErrorDetails`

    - `error_code: "settings_history_limit_exceeded"`

### rbac_group_managed_settings_not_found

HTTP status 404

- `error_code: "rbac_group_managed_settings_not_found"`

  This RBAC Group has no Claude Code managed settings.

  - `details: BetaRBACGroupManagedSettingsNotFoundErrorDetails`

    - `error_code: "rbac_group_managed_settings_not_found"`

## Managed Settings › Configuration

### Get Claude Code Managed Settings Configuration

**GET** `/v1/organizations/claude_code/managed_settings/configuration`

Retrieve the organization's Claude Code managed settings mode and RBAC Group order.

**Accepted credentials:** an organization-level Admin API key with the `read:claude_code_managed_settings` scope.

Every request must include the beta header `anthropic-beta: ce-claude-code-managed-settings-2026-10-06`. A request without it, or from an organization not enabled for this beta, returns `404`. The Claude Code Managed Settings API is in beta and is available to Claude Enterprise organizations only.

#### Headers

- `"anthropic-version": optional string`

  The version of the Claude API you want to use.

  Read more about versioning and our version history [here](https://platform.claude.com/docs/en/api/versioning?sdk=http).

- `"anthropic-beta": array of AnthropicBeta`

  This endpoint is in beta: requests must send `ce-claude-code-managed-settings-2026-10-06` in this header.

  - `string`

  - `"computer-use-2024-10-22"`

  - `"computer-use-2025-01-24"`

  - `"output-128k-2025-02-19"`

  - `"mcp-client-2025-04-04"`

  - `"mcp-client-2025-11-20"`

  - `"dev-full-thinking-2025-05-14"`

  - `"interleaved-thinking-2025-05-14"`

  - `"code-execution-2025-05-22"`

  - `"context-1m-2025-08-07"`

  - `"context-management-2025-06-27"`

  - `"model-context-window-exceeded-2025-08-26"`

  - `"fast-mode-2026-02-01"`

  - `"output-300k-2026-03-24"`

  - `"user-profiles-2026-03-24"`

  - `"user-profiles-2026-08-18"`

  - `"user-profiles-2026-09-04"`

  - `"advisor-tool-2026-03-01"`

  - `"managed-agents-2026-04-01"`

  - `"dreaming-2026-04-21"`

  - `"thinking-token-count-2026-05-13"`

  - `"server-side-fallback-2026-06-01"`

  - `"server-side-fallback-2026-07-01"`

  - `"fallback-credit-2026-06-01"`

  - `"fallback-credit-2026-07-01"`

  - `"agent-memory-2026-07-22"`

  - `"mid-conversation-tool-changes-2026-07-01"`

  - `"compact-2026-01-12"`

  - `"computer-use-2025-11-24"`

  - `"mcp-tunnels-2026-06-22"`

  - `"structured-outputs-2025-11-13"`

  - `"task-budgets-2026-03-13"`

  - `"thinking-display-updates-2026-08-18"`

  - `"mid-conversation-output-config-2026-07-01"`

  - `"thinking-binding-controls-2026-08-01"`

  - `"mid-conversation-system-clear-at-2026-08-21"`

  - `"compact-2026-09-04"`

  - `"inline-tools-2026-09-15"`

  - `"mcp-client-2026-09-15"`

  - `"ce-plugins-2026-09-01"`

  - `"spend-limit-reads-2026-09-26"`

  - `"telemetry-destinations-2026-08-11"`

  - `"webhooks-2026-10-07"`

  - `"admin-user-sign-out-2026-10-08"`

  - `"message-threads-2026-08-12"`

  - `"analytics-usage-cost-2026-08-24"`

  - `"experimental-claude-tag-2026-10-21"`

  - `"admin-ip-allowlist-2026-10-22"`

  - `"ce-claude-code-managed-settings-2026-10-06"`

  - `"ce-connectors-2026-09-16"`

  - `"ce-project-tags-2026-10-09"`

  - `"efs-2026-10-01"`

  - `"google-managed-data-controls-2026-09-01"`

  - `"mcp-client-2026-11-21"`

  - `"platform-efs-attestation-2026-11-05"`

  - `"resumption-2026-10-08"`

  - `"thinking-display-titles-2026-12-01"`

  - `"user-profiles-billing-2026-10-01"`

#### Returns

- `BetaClaudeCodeManagedSettingsConfiguration object`

  - `type: "claude_code_managed_settings_configuration"`

    Always `claude_code_managed_settings_configuration`.

    default: claude_code_managed_settings_configuration

  - `mode: BetaClaudeCodeManagedSettingsMode`

    How the organization serves managed settings. In `organization` mode every member receives the organization settings, which are set in claude.ai. In `rbac_groups` mode each member receives the settings of the first RBAC Group in `rbac_group_order` that they belong to. A member in none of them receives the default settings, or no settings if no default is set.

    - `BetaClaudeCodeManagedSettingsOrganizationMode object`

      - `type: "organization"`

        Always `organization`.

        default: organization

    - `BetaClaudeCodeManagedSettingsRBACGroupsMode object`

      - `type: "rbac_groups"`

        Always `rbac_groups`.

        default: rbac_groups

  - `mode_updated_at: string or null`

    When the mode last changed, in RFC 3339 format, or `null` if it never has.

    format: date-time

  - `rbac_group_order: array of string`

    The ID of every RBAC Group with settings, deleted groups included, highest precedence first.

  - `rbac_group_order_version: string`

    An opaque version of `rbac_group_order`, which changes whenever the order does. Send it back with a new order.

#### Example

```bash
curl https://api.anthropic.com/v1/organizations/claude_code/managed_settings/configuration \
    -H 'anthropic-version: 2026-10-21' \
    -H 'anthropic-beta: ce-claude-code-managed-settings-2026-10-06' \
    -H "Authorization: Bearer $ANTHROPIC_API_KEY"
```

##### Response (200)

```json
{
  "mode": {
    "type": "organization"
  },
  "mode_updated_at": "2019-12-27T18:11:19.117Z",
  "rbac_group_order": [
    "rbac_group_012rppKaSVsmTo6NqRDXQXNF"
  ],
  "rbac_group_order_version": "rbac_group_order_version",
  "type": "claude_code_managed_settings_configuration"
}
```

### Update Claude Code Managed Settings Configuration

**POST** `/v1/organizations/claude_code/managed_settings/configuration`

Change the organization's Claude Code managed settings mode, the RBAC Group order, or both, in one atomic write.

To change the order, send `rbac_group_order` with the `rbac_group_order_version` from the read the change is based on. If the order has changed since that read, the request returns `409`: read it again and retry. To switch modes only if the order has not changed, send the current `rbac_group_order` and `rbac_group_order_version` with the new `mode`.

A switch to `rbac_groups` mode with no RBAC Group settings and no default settings copies the organization settings into a new default, in the same write, so members keep the settings they had. The copy does not follow later changes to the organization settings. If the organization settings cannot be copied, the request returns `400` and changes nothing. If they cannot be read, are over 1 MiB or are not valid, setting the default settings first avoids the copy.

After a switch to `rbac_groups` mode, a member in no listed RBAC Group receives the default settings, or no settings if no default is set, not the organization settings.

**Accepted credentials:** an organization-level Admin API key with the `write:claude_code_managed_settings` scope.

Every request must include the beta header `anthropic-beta: ce-claude-code-managed-settings-2026-10-06`. A request without it, or from an organization not enabled for this beta, returns `404`. The Claude Code Managed Settings API is in beta and is available to Claude Enterprise organizations only.

A write that returns `503` may have applied. Retrying it is safe.

#### Headers

- `"anthropic-version": optional string`

  The version of the Claude API you want to use.

  Read more about versioning and our version history [here](https://platform.claude.com/docs/en/api/versioning?sdk=http).

- `"anthropic-beta": array of AnthropicBeta`

  This endpoint is in beta: requests must send `ce-claude-code-managed-settings-2026-10-06` in this header.

  - `string`

  - `"computer-use-2024-10-22"`

  - `"computer-use-2025-01-24"`

  - `"output-128k-2025-02-19"`

  - `"mcp-client-2025-04-04"`

  - `"mcp-client-2025-11-20"`

  - `"dev-full-thinking-2025-05-14"`

  - `"interleaved-thinking-2025-05-14"`

  - `"code-execution-2025-05-22"`

  - `"context-1m-2025-08-07"`

  - `"context-management-2025-06-27"`

  - `"model-context-window-exceeded-2025-08-26"`

  - `"fast-mode-2026-02-01"`

  - `"output-300k-2026-03-24"`

  - `"user-profiles-2026-03-24"`

  - `"user-profiles-2026-08-18"`

  - `"user-profiles-2026-09-04"`

  - `"advisor-tool-2026-03-01"`

  - `"managed-agents-2026-04-01"`

  - `"dreaming-2026-04-21"`

  - `"thinking-token-count-2026-05-13"`

  - `"server-side-fallback-2026-06-01"`

  - `"server-side-fallback-2026-07-01"`

  - `"fallback-credit-2026-06-01"`

  - `"fallback-credit-2026-07-01"`

  - `"agent-memory-2026-07-22"`

  - `"mid-conversation-tool-changes-2026-07-01"`

  - `"compact-2026-01-12"`

  - `"computer-use-2025-11-24"`

  - `"mcp-tunnels-2026-06-22"`

  - `"structured-outputs-2025-11-13"`

  - `"task-budgets-2026-03-13"`

  - `"thinking-display-updates-2026-08-18"`

  - `"mid-conversation-output-config-2026-07-01"`

  - `"thinking-binding-controls-2026-08-01"`

  - `"mid-conversation-system-clear-at-2026-08-21"`

  - `"compact-2026-09-04"`

  - `"inline-tools-2026-09-15"`

  - `"mcp-client-2026-09-15"`

  - `"ce-plugins-2026-09-01"`

  - `"spend-limit-reads-2026-09-26"`

  - `"telemetry-destinations-2026-08-11"`

  - `"webhooks-2026-10-07"`

  - `"admin-user-sign-out-2026-10-08"`

  - `"message-threads-2026-08-12"`

  - `"analytics-usage-cost-2026-08-24"`

  - `"experimental-claude-tag-2026-10-21"`

  - `"admin-ip-allowlist-2026-10-22"`

  - `"ce-claude-code-managed-settings-2026-10-06"`

  - `"ce-connectors-2026-09-16"`

  - `"ce-project-tags-2026-10-09"`

  - `"efs-2026-10-01"`

  - `"google-managed-data-controls-2026-09-01"`

  - `"mcp-client-2026-11-21"`

  - `"platform-efs-attestation-2026-11-05"`

  - `"resumption-2026-10-08"`

  - `"thinking-display-titles-2026-12-01"`

  - `"user-profiles-billing-2026-10-01"`

#### Body parameters

- `mode: optional BetaClaudeCodeManagedSettingsModeParam`

  The new mode, as an object such as `{"type": "rbac_groups"}`.

  - `BetaClaudeCodeManagedSettingsOrganizationModeParam object`

    - `type: "organization"`

  - `BetaClaudeCodeManagedSettingsRBACGroupsModeParam object`

    - `type: "rbac_groups"`

- `rbac_group_order: optional array of string`

  Every RBAC Group that has settings, each listed once, in the new order, highest precedence first. Requires `rbac_group_order_version`.

- `rbac_group_order_version: optional string`

  The `rbac_group_order_version` from the read this change is based on. Requires `rbac_group_order`.

#### Returns

- `BetaClaudeCodeManagedSettingsConfiguration object`

  - `type: "claude_code_managed_settings_configuration"`

    Always `claude_code_managed_settings_configuration`.

    default: claude_code_managed_settings_configuration

  - `mode: BetaClaudeCodeManagedSettingsMode`

    How the organization serves managed settings. In `organization` mode every member receives the organization settings, which are set in claude.ai. In `rbac_groups` mode each member receives the settings of the first RBAC Group in `rbac_group_order` that they belong to. A member in none of them receives the default settings, or no settings if no default is set.

    - `BetaClaudeCodeManagedSettingsOrganizationMode object`

      - `type: "organization"`

        Always `organization`.

        default: organization

    - `BetaClaudeCodeManagedSettingsRBACGroupsMode object`

      - `type: "rbac_groups"`

        Always `rbac_groups`.

        default: rbac_groups

  - `mode_updated_at: string or null`

    When the mode last changed, in RFC 3339 format, or `null` if it never has.

    format: date-time

  - `rbac_group_order: array of string`

    The ID of every RBAC Group with settings, deleted groups included, highest precedence first.

  - `rbac_group_order_version: string`

    An opaque version of `rbac_group_order`, which changes whenever the order does. Send it back with a new order.

#### Errors

Any method can also return the general [HTTP errors](https://platform.claude.com/docs/en/api/errors?sdk=http).

Each code below is the value of `error.details.error_code` in the response body.

- `cmek_key_disabled` (HTTP status 400)

  The workspace's customer-managed encryption key is disabled or revoked. Re-enable the key, then retry.

- `request_body_timeout` (HTTP status 400)

  The request body did not finish arriving in time, so nothing was done. Send a smaller body, or send it over a faster connection.

- `settings_document_limit_exceeded` (HTTP status 400)

  The organization has reached its limit of settings documents, counting unused ones. An owner can remove unused documents in claude.ai. Deleting a group's settings or clearing the default settings also frees a document, if nothing else uses it. None of these works once the organization has also reached its settings history limit.

- `settings_history_limit_exceeded` (HTTP status 400)

  The organization has reached its settings history limit, a cap on stored versions of its settings documents. Nothing in the API or claude.ai lowers the count, so contact support. Creating or deleting group settings, creating or clearing the default settings, and reordering are refused. Changing the mode still works, unless it would copy the organization settings into a new default.

- `sandbox_egress_restricted` (HTTP status 403)

  The request came from a Claude sandbox with restricted network access, which is not allowed to make this request. Send it from outside the sandbox, or from a sandbox with unrestricted network access.

#### Example

```bash
curl https://api.anthropic.com/v1/organizations/claude_code/managed_settings/configuration \
    -H 'Content-Type: application/json' \
    -H 'anthropic-version: 2026-10-21' \
    -H 'anthropic-beta: ce-claude-code-managed-settings-2026-10-06' \
    -H "Authorization: Bearer $ANTHROPIC_API_KEY" \
    -d '{}'
```

##### Response (200)

```json
{
  "mode": {
    "type": "organization"
  },
  "mode_updated_at": "2019-12-27T18:11:19.117Z",
  "rbac_group_order": [
    "rbac_group_012rppKaSVsmTo6NqRDXQXNF"
  ],
  "rbac_group_order_version": "rbac_group_order_version",
  "type": "claude_code_managed_settings_configuration"
}
```

## Managed Settings › RBAC Groups

### List RBAC Group Claude Code Managed Settings

**GET** `/v1/organizations/claude_code/managed_settings/rbac_groups`

List the RBAC Groups that have Claude Code managed settings, highest precedence first.

Each entry gives the group's status and timestamps, not its settings. The list includes deleted groups that still have settings, and leaves out the default settings. If the order changes between pages, the request returns `409`: list again from the first page.

**Accepted credentials:** an organization-level Admin API key with the `read:claude_code_managed_settings` scope.

Every request must include the beta header `anthropic-beta: ce-claude-code-managed-settings-2026-10-06`. A request without it, or from an organization not enabled for this beta, returns `404`. The Claude Code Managed Settings API is in beta and is available to Claude Enterprise organizations only.

#### Query parameters

- `limit: optional number`

  Number of items to return per page.

  Defaults to `20`. Ranges from `1` to `100`.

  minimum: 1, maximum: 100

- `page: optional string`

  Optionally set to the `next_page` token from the previous response.

#### Headers

- `"anthropic-version": optional string`

  The version of the Claude API you want to use.

  Read more about versioning and our version history [here](https://platform.claude.com/docs/en/api/versioning?sdk=http).

- `"anthropic-beta": array of AnthropicBeta`

  This endpoint is in beta: requests must send `ce-claude-code-managed-settings-2026-10-06` in this header.

  - `string`

  - `"computer-use-2024-10-22"`

  - `"computer-use-2025-01-24"`

  - `"output-128k-2025-02-19"`

  - `"mcp-client-2025-04-04"`

  - `"mcp-client-2025-11-20"`

  - `"dev-full-thinking-2025-05-14"`

  - `"interleaved-thinking-2025-05-14"`

  - `"code-execution-2025-05-22"`

  - `"context-1m-2025-08-07"`

  - `"context-management-2025-06-27"`

  - `"model-context-window-exceeded-2025-08-26"`

  - `"fast-mode-2026-02-01"`

  - `"output-300k-2026-03-24"`

  - `"user-profiles-2026-03-24"`

  - `"user-profiles-2026-08-18"`

  - `"user-profiles-2026-09-04"`

  - `"advisor-tool-2026-03-01"`

  - `"managed-agents-2026-04-01"`

  - `"dreaming-2026-04-21"`

  - `"thinking-token-count-2026-05-13"`

  - `"server-side-fallback-2026-06-01"`

  - `"server-side-fallback-2026-07-01"`

  - `"fallback-credit-2026-06-01"`

  - `"fallback-credit-2026-07-01"`

  - `"agent-memory-2026-07-22"`

  - `"mid-conversation-tool-changes-2026-07-01"`

  - `"compact-2026-01-12"`

  - `"computer-use-2025-11-24"`

  - `"mcp-tunnels-2026-06-22"`

  - `"structured-outputs-2025-11-13"`

  - `"task-budgets-2026-03-13"`

  - `"thinking-display-updates-2026-08-18"`

  - `"mid-conversation-output-config-2026-07-01"`

  - `"thinking-binding-controls-2026-08-01"`

  - `"mid-conversation-system-clear-at-2026-08-21"`

  - `"compact-2026-09-04"`

  - `"inline-tools-2026-09-15"`

  - `"mcp-client-2026-09-15"`

  - `"ce-plugins-2026-09-01"`

  - `"spend-limit-reads-2026-09-26"`

  - `"telemetry-destinations-2026-08-11"`

  - `"webhooks-2026-10-07"`

  - `"admin-user-sign-out-2026-10-08"`

  - `"message-threads-2026-08-12"`

  - `"analytics-usage-cost-2026-08-24"`

  - `"experimental-claude-tag-2026-10-21"`

  - `"admin-ip-allowlist-2026-10-22"`

  - `"ce-claude-code-managed-settings-2026-10-06"`

  - `"ce-connectors-2026-09-16"`

  - `"ce-project-tags-2026-10-09"`

  - `"efs-2026-10-01"`

  - `"google-managed-data-controls-2026-09-01"`

  - `"mcp-client-2026-11-21"`

  - `"platform-efs-attestation-2026-11-05"`

  - `"resumption-2026-10-08"`

  - `"thinking-display-titles-2026-12-01"`

  - `"user-profiles-billing-2026-10-01"`

#### Returns

- `data: array of BetaClaudeCodeRBACGroupManagedSettingsSummary`

  The RBAC Groups with settings on this page, highest precedence first.

  - `type: "claude_code_rbac_group_managed_settings_summary"`

    Always `claude_code_rbac_group_managed_settings_summary`.

    default: claude_code_rbac_group_managed_settings_summary

  - `created_at: string`

    When the settings document this group uses was first stored, in RFC 3339 format. This can be earlier than when the group got its settings, and it changes if the group gets a different document.

    format: date-time

  - `rbac_group_id: string`

    The RBAC Group's ID, prefixed `rbac_group_`.

  - `rbac_group_status: BetaClaudeCodeRBACGroupStatus`

    Whether the group is still one of the organization's RBAC Groups. Its `type` is `active` if it is, `deleted` if it is not, and `unknown` if that cannot be checked right now. A deleted group's settings stay in `rbac_group_order` but match no member.

    - `BetaClaudeCodeRBACGroupStatusActive object`

      - `type: "active"`

        Always `active`.

        default: active

    - `BetaClaudeCodeRBACGroupStatusDeleted object`

      - `type: "deleted"`

        Always `deleted`.

        default: deleted

    - `BetaClaudeCodeRBACGroupStatusUnknown object`

      - `type: "unknown"`

        Always `unknown`.

        default: unknown

  - `updated_at: string`

    When this group's settings or its position in the order last changed, in RFC 3339 format. Its position changes whenever the number of groups ahead of it changes.

    format: date-time

- `next_page: string or null`

  Token to provide in as `page` in the subsequent request to retrieve the next page of data.

#### Example

```bash
curl https://api.anthropic.com/v1/organizations/claude_code/managed_settings/rbac_groups \
    -H 'anthropic-version: 2026-10-21' \
    -H 'anthropic-beta: ce-claude-code-managed-settings-2026-10-06' \
    -H "Authorization: Bearer $ANTHROPIC_API_KEY"
```

##### Response (200)

```json
{
  "data": [
    {
      "created_at": "2019-12-27T18:11:19.117Z",
      "rbac_group_id": "rbac_group_012rppKaSVsmTo6NqRDXQXNF",
      "rbac_group_status": {
        "type": "active"
      },
      "type": "claude_code_rbac_group_managed_settings_summary",
      "updated_at": "2019-12-27T18:11:19.117Z"
    }
  ],
  "next_page": "next_page"
}
```

### Get RBAC Group Claude Code Managed Settings

**GET** `/v1/organizations/claude_code/managed_settings/rbac_groups/{rbac_group_id}`

Retrieve an RBAC Group's Claude Code managed settings.

**Accepted credentials:** an organization-level Admin API key with the `read:claude_code_managed_settings` scope.

Every request must include the beta header `anthropic-beta: ce-claude-code-managed-settings-2026-10-06`. A request without it, or from an organization not enabled for this beta, returns `404`. The Claude Code Managed Settings API is in beta and is available to Claude Enterprise organizations only.

#### Path parameters

- `rbac_group_id: string`

  The RBAC Group's ID, prefixed `rbac_group_`.

#### Headers

- `"anthropic-version": optional string`

  The version of the Claude API you want to use.

  Read more about versioning and our version history [here](https://platform.claude.com/docs/en/api/versioning?sdk=http).

- `"anthropic-beta": array of AnthropicBeta`

  This endpoint is in beta: requests must send `ce-claude-code-managed-settings-2026-10-06` in this header.

  - `string`

  - `"computer-use-2024-10-22"`

  - `"computer-use-2025-01-24"`

  - `"output-128k-2025-02-19"`

  - `"mcp-client-2025-04-04"`

  - `"mcp-client-2025-11-20"`

  - `"dev-full-thinking-2025-05-14"`

  - `"interleaved-thinking-2025-05-14"`

  - `"code-execution-2025-05-22"`

  - `"context-1m-2025-08-07"`

  - `"context-management-2025-06-27"`

  - `"model-context-window-exceeded-2025-08-26"`

  - `"fast-mode-2026-02-01"`

  - `"output-300k-2026-03-24"`

  - `"user-profiles-2026-03-24"`

  - `"user-profiles-2026-08-18"`

  - `"user-profiles-2026-09-04"`

  - `"advisor-tool-2026-03-01"`

  - `"managed-agents-2026-04-01"`

  - `"dreaming-2026-04-21"`

  - `"thinking-token-count-2026-05-13"`

  - `"server-side-fallback-2026-06-01"`

  - `"server-side-fallback-2026-07-01"`

  - `"fallback-credit-2026-06-01"`

  - `"fallback-credit-2026-07-01"`

  - `"agent-memory-2026-07-22"`

  - `"mid-conversation-tool-changes-2026-07-01"`

  - `"compact-2026-01-12"`

  - `"computer-use-2025-11-24"`

  - `"mcp-tunnels-2026-06-22"`

  - `"structured-outputs-2025-11-13"`

  - `"task-budgets-2026-03-13"`

  - `"thinking-display-updates-2026-08-18"`

  - `"mid-conversation-output-config-2026-07-01"`

  - `"thinking-binding-controls-2026-08-01"`

  - `"mid-conversation-system-clear-at-2026-08-21"`

  - `"compact-2026-09-04"`

  - `"inline-tools-2026-09-15"`

  - `"mcp-client-2026-09-15"`

  - `"ce-plugins-2026-09-01"`

  - `"spend-limit-reads-2026-09-26"`

  - `"telemetry-destinations-2026-08-11"`

  - `"webhooks-2026-10-07"`

  - `"admin-user-sign-out-2026-10-08"`

  - `"message-threads-2026-08-12"`

  - `"analytics-usage-cost-2026-08-24"`

  - `"experimental-claude-tag-2026-10-21"`

  - `"admin-ip-allowlist-2026-10-22"`

  - `"ce-claude-code-managed-settings-2026-10-06"`

  - `"ce-connectors-2026-09-16"`

  - `"ce-project-tags-2026-10-09"`

  - `"efs-2026-10-01"`

  - `"google-managed-data-controls-2026-09-01"`

  - `"mcp-client-2026-11-21"`

  - `"platform-efs-attestation-2026-11-05"`

  - `"resumption-2026-10-08"`

  - `"thinking-display-titles-2026-12-01"`

  - `"user-profiles-billing-2026-10-01"`

#### Returns

- `BetaClaudeCodeRBACGroupManagedSettings object`

  - `type: "claude_code_rbac_group_managed_settings"`

    Always `claude_code_rbac_group_managed_settings`.

    default: claude_code_rbac_group_managed_settings

  - `created_at: string`

    When the settings document this group uses was first stored, in RFC 3339 format. This can be earlier than when the group got its settings, and it changes if the group gets a different document.

    format: date-time

  - `rbac_group_id: string`

    The RBAC Group's ID, prefixed `rbac_group_`.

  - `rbac_group_status: BetaClaudeCodeRBACGroupStatus`

    Whether the group is still one of the organization's RBAC Groups. Its `type` is `active` if it is, `deleted` if it is not, and `unknown` if that cannot be checked right now. A deleted group's settings stay in `rbac_group_order` but match no member.

    - `BetaClaudeCodeRBACGroupStatusActive object`

      - `type: "active"`

        Always `active`.

        default: active

    - `BetaClaudeCodeRBACGroupStatusDeleted object`

      - `type: "deleted"`

        Always `deleted`.

        default: deleted

    - `BetaClaudeCodeRBACGroupStatusUnknown object`

      - `type: "unknown"`

        Always `unknown`.

        default: unknown

  - `settings: map[unknown] or null`

    The group's settings document, or `null` if it can no longer be read. Replacing it fixes this.

  - `updated_at: string`

    When this group's settings or its position in the order last changed, in RFC 3339 format. Its position changes whenever the number of groups ahead of it changes.

    format: date-time

#### Errors

Any method can also return the general [HTTP errors](https://platform.claude.com/docs/en/api/errors?sdk=http).

Each code below is the value of `error.details.error_code` in the response body.

- `cmek_feature_unsupported` (HTTP status 400)

  This stored settings document currently cannot be read or replaced. Contact support, or, if you no longer need these settings, delete the group's settings or clear the default.

- `cmek_key_disabled` (HTTP status 400)

  The workspace's customer-managed encryption key is disabled or revoked. Re-enable the key, then retry.

- `rbac_group_managed_settings_not_found` (HTTP status 404)

  This RBAC Group has no Claude Code managed settings.

#### Example

```bash
curl https://api.anthropic.com/v1/organizations/claude_code/managed_settings/rbac_groups/$RBAC_GROUP_ID \
    -H 'anthropic-version: 2026-10-21' \
    -H 'anthropic-beta: ce-claude-code-managed-settings-2026-10-06' \
    -H "Authorization: Bearer $ANTHROPIC_API_KEY"
```

##### Response (200)

```json
{
  "created_at": "2019-12-27T18:11:19.117Z",
  "rbac_group_id": "rbac_group_012rppKaSVsmTo6NqRDXQXNF",
  "rbac_group_status": {
    "type": "active"
  },
  "settings": {
    "foo": "bar"
  },
  "type": "claude_code_rbac_group_managed_settings",
  "updated_at": "2019-12-27T18:11:19.117Z"
}
```

### Set RBAC Group Claude Code Managed Settings

**POST** `/v1/organizations/claude_code/managed_settings/rbac_groups/{rbac_group_id}`

Create or replace an RBAC Group's Claude Code managed settings.

New settings join the end of `rbac_group_order`, and existing settings keep their place. Until the group is moved up, its members who also belong to an earlier group keep that group's settings. In `organization` mode a write changes no member's settings until the organization switches to `rbac_groups` mode. Once a group has settings, that switch no longer copies the organization settings into default settings, so members in no RBAC Group in `rbac_group_order` receive no settings unless you set the default settings before the switch.

Get the group's ID from the RBAC Groups API. One key can hold `read:rbac_groups` and `write:claude_code_managed_settings`.

**Accepted credentials:** an organization-level Admin API key with the `write:claude_code_managed_settings` scope.

Every request must include the beta header `anthropic-beta: ce-claude-code-managed-settings-2026-10-06`. A request without it, or from an organization not enabled for this beta, returns `404`. The Claude Code Managed Settings API is in beta and is available to Claude Enterprise organizations only.

A write that returns `503` may have applied. Retrying it is safe.

#### Path parameters

- `rbac_group_id: string`

  The RBAC Group's ID, prefixed `rbac_group_`.

#### Headers

- `"anthropic-version": optional string`

  The version of the Claude API you want to use.

  Read more about versioning and our version history [here](https://platform.claude.com/docs/en/api/versioning?sdk=http).

- `"anthropic-beta": array of AnthropicBeta`

  This endpoint is in beta: requests must send `ce-claude-code-managed-settings-2026-10-06` in this header.

  - `string`

  - `"computer-use-2024-10-22"`

  - `"computer-use-2025-01-24"`

  - `"output-128k-2025-02-19"`

  - `"mcp-client-2025-04-04"`

  - `"mcp-client-2025-11-20"`

  - `"dev-full-thinking-2025-05-14"`

  - `"interleaved-thinking-2025-05-14"`

  - `"code-execution-2025-05-22"`

  - `"context-1m-2025-08-07"`

  - `"context-management-2025-06-27"`

  - `"model-context-window-exceeded-2025-08-26"`

  - `"fast-mode-2026-02-01"`

  - `"output-300k-2026-03-24"`

  - `"user-profiles-2026-03-24"`

  - `"user-profiles-2026-08-18"`

  - `"user-profiles-2026-09-04"`

  - `"advisor-tool-2026-03-01"`

  - `"managed-agents-2026-04-01"`

  - `"dreaming-2026-04-21"`

  - `"thinking-token-count-2026-05-13"`

  - `"server-side-fallback-2026-06-01"`

  - `"server-side-fallback-2026-07-01"`

  - `"fallback-credit-2026-06-01"`

  - `"fallback-credit-2026-07-01"`

  - `"agent-memory-2026-07-22"`

  - `"mid-conversation-tool-changes-2026-07-01"`

  - `"compact-2026-01-12"`

  - `"computer-use-2025-11-24"`

  - `"mcp-tunnels-2026-06-22"`

  - `"structured-outputs-2025-11-13"`

  - `"task-budgets-2026-03-13"`

  - `"thinking-display-updates-2026-08-18"`

  - `"mid-conversation-output-config-2026-07-01"`

  - `"thinking-binding-controls-2026-08-01"`

  - `"mid-conversation-system-clear-at-2026-08-21"`

  - `"compact-2026-09-04"`

  - `"inline-tools-2026-09-15"`

  - `"mcp-client-2026-09-15"`

  - `"ce-plugins-2026-09-01"`

  - `"spend-limit-reads-2026-09-26"`

  - `"telemetry-destinations-2026-08-11"`

  - `"webhooks-2026-10-07"`

  - `"admin-user-sign-out-2026-10-08"`

  - `"message-threads-2026-08-12"`

  - `"analytics-usage-cost-2026-08-24"`

  - `"experimental-claude-tag-2026-10-21"`

  - `"admin-ip-allowlist-2026-10-22"`

  - `"ce-claude-code-managed-settings-2026-10-06"`

  - `"ce-connectors-2026-09-16"`

  - `"ce-project-tags-2026-10-09"`

  - `"efs-2026-10-01"`

  - `"google-managed-data-controls-2026-09-01"`

  - `"mcp-client-2026-11-21"`

  - `"platform-efs-attestation-2026-11-05"`

  - `"resumption-2026-10-08"`

  - `"thinking-display-titles-2026-12-01"`

  - `"user-profiles-billing-2026-10-01"`

#### Body parameters

- `settings: map[unknown]`

  The whole settings document, a JSON object of Claude Code managed settings. It replaces any stored document. At most 1 MiB, measured as compact JSON with non-ASCII characters written as Unicode escapes.

#### Returns

- `BetaClaudeCodeRBACGroupManagedSettings object`

  - `type: "claude_code_rbac_group_managed_settings"`

    Always `claude_code_rbac_group_managed_settings`.

    default: claude_code_rbac_group_managed_settings

  - `created_at: string`

    When the settings document this group uses was first stored, in RFC 3339 format. This can be earlier than when the group got its settings, and it changes if the group gets a different document.

    format: date-time

  - `rbac_group_id: string`

    The RBAC Group's ID, prefixed `rbac_group_`.

  - `rbac_group_status: BetaClaudeCodeRBACGroupStatus`

    Whether the group is still one of the organization's RBAC Groups. Its `type` is `active` if it is, `deleted` if it is not, and `unknown` if that cannot be checked right now. A deleted group's settings stay in `rbac_group_order` but match no member.

    - `BetaClaudeCodeRBACGroupStatusActive object`

      - `type: "active"`

        Always `active`.

        default: active

    - `BetaClaudeCodeRBACGroupStatusDeleted object`

      - `type: "deleted"`

        Always `deleted`.

        default: deleted

    - `BetaClaudeCodeRBACGroupStatusUnknown object`

      - `type: "unknown"`

        Always `unknown`.

        default: unknown

  - `settings: map[unknown] or null`

    The group's settings document, or `null` if it can no longer be read. Replacing it fixes this.

  - `updated_at: string`

    When this group's settings or its position in the order last changed, in RFC 3339 format. Its position changes whenever the number of groups ahead of it changes.

    format: date-time

#### Errors

Any method can also return the general [HTTP errors](https://platform.claude.com/docs/en/api/errors?sdk=http).

Each code below is the value of `error.details.error_code` in the response body.

- `cmek_feature_unsupported` (HTTP status 400)

  This stored settings document currently cannot be read or replaced. Contact support, or, if you no longer need these settings, delete the group's settings or clear the default.

- `cmek_key_disabled` (HTTP status 400)

  The workspace's customer-managed encryption key is disabled or revoked. Re-enable the key, then retry.

- `rbac_group_order_limit_exceeded` (HTTP status 400)

  The RBAC Group order already has the most groups allowed. Delete another group's settings first.

- `request_body_timeout` (HTTP status 400)

  The request body did not finish arriving in time, so nothing was done. Send a smaller body, or send it over a faster connection.

- `settings_document_limit_exceeded` (HTTP status 400)

  The organization has reached its limit of settings documents, counting unused ones. An owner can remove unused documents in claude.ai. Deleting a group's settings or clearing the default settings also frees a document, if nothing else uses it. None of these works once the organization has also reached its settings history limit.

- `settings_history_limit_exceeded` (HTTP status 400)

  The organization has reached its settings history limit, a cap on stored versions of its settings documents. Nothing in the API or claude.ai lowers the count, so contact support. Creating or deleting group settings, creating or clearing the default settings, and reordering are refused. Changing the mode still works, unless it would copy the organization settings into a new default.

- `sandbox_egress_restricted` (HTTP status 403)

  The request came from a Claude sandbox with restricted network access, which is not allowed to make this request. Send it from outside the sandbox, or from a sandbox with unrestricted network access.

- `rbac_group_not_found` (HTTP status 404)

  The RBAC Group is not one of the organization's groups.

#### Example

```bash
curl https://api.anthropic.com/v1/organizations/claude_code/managed_settings/rbac_groups/$RBAC_GROUP_ID \
    -H 'Content-Type: application/json' \
    -H 'anthropic-version: 2026-10-21' \
    -H 'anthropic-beta: ce-claude-code-managed-settings-2026-10-06' \
    -H "Authorization: Bearer $ANTHROPIC_API_KEY" \
    -d '{
          "settings": {
            "permissions": {
              "deny": [
                "Read(./.env)"
              ]
            }
          }
        }'
```

##### Response (200)

```json
{
  "created_at": "2019-12-27T18:11:19.117Z",
  "rbac_group_id": "rbac_group_012rppKaSVsmTo6NqRDXQXNF",
  "rbac_group_status": {
    "type": "active"
  },
  "settings": {
    "foo": "bar"
  },
  "type": "claude_code_rbac_group_managed_settings",
  "updated_at": "2019-12-27T18:11:19.117Z"
}
```

### Delete RBAC Group Claude Code Managed Settings

**DELETE** `/v1/organizations/claude_code/managed_settings/rbac_groups/{rbac_group_id}`

Delete an RBAC Group's Claude Code managed settings and remove the group from `rbac_group_order`.

A group with no settings returns `404` with the error code `rbac_group_managed_settings_not_found`. That code on a retry of a delete that returned `503` means the settings are gone.

**Accepted credentials:** an organization-level Admin API key with the `write:claude_code_managed_settings` scope.

Every request must include the beta header `anthropic-beta: ce-claude-code-managed-settings-2026-10-06`. A request without it, or from an organization not enabled for this beta, returns `404`. The Claude Code Managed Settings API is in beta and is available to Claude Enterprise organizations only.

A write that returns `503` may have applied. Retrying it is safe.

#### Path parameters

- `rbac_group_id: string`

  The RBAC Group's ID, prefixed `rbac_group_`.

#### Headers

- `"anthropic-version": optional string`

  The version of the Claude API you want to use.

  Read more about versioning and our version history [here](https://platform.claude.com/docs/en/api/versioning?sdk=http).

- `"anthropic-beta": array of AnthropicBeta`

  This endpoint is in beta: requests must send `ce-claude-code-managed-settings-2026-10-06` in this header.

  - `string`

  - `"computer-use-2024-10-22"`

  - `"computer-use-2025-01-24"`

  - `"output-128k-2025-02-19"`

  - `"mcp-client-2025-04-04"`

  - `"mcp-client-2025-11-20"`

  - `"dev-full-thinking-2025-05-14"`

  - `"interleaved-thinking-2025-05-14"`

  - `"code-execution-2025-05-22"`

  - `"context-1m-2025-08-07"`

  - `"context-management-2025-06-27"`

  - `"model-context-window-exceeded-2025-08-26"`

  - `"fast-mode-2026-02-01"`

  - `"output-300k-2026-03-24"`

  - `"user-profiles-2026-03-24"`

  - `"user-profiles-2026-08-18"`

  - `"user-profiles-2026-09-04"`

  - `"advisor-tool-2026-03-01"`

  - `"managed-agents-2026-04-01"`

  - `"dreaming-2026-04-21"`

  - `"thinking-token-count-2026-05-13"`

  - `"server-side-fallback-2026-06-01"`

  - `"server-side-fallback-2026-07-01"`

  - `"fallback-credit-2026-06-01"`

  - `"fallback-credit-2026-07-01"`

  - `"agent-memory-2026-07-22"`

  - `"mid-conversation-tool-changes-2026-07-01"`

  - `"compact-2026-01-12"`

  - `"computer-use-2025-11-24"`

  - `"mcp-tunnels-2026-06-22"`

  - `"structured-outputs-2025-11-13"`

  - `"task-budgets-2026-03-13"`

  - `"thinking-display-updates-2026-08-18"`

  - `"mid-conversation-output-config-2026-07-01"`

  - `"thinking-binding-controls-2026-08-01"`

  - `"mid-conversation-system-clear-at-2026-08-21"`

  - `"compact-2026-09-04"`

  - `"inline-tools-2026-09-15"`

  - `"mcp-client-2026-09-15"`

  - `"ce-plugins-2026-09-01"`

  - `"spend-limit-reads-2026-09-26"`

  - `"telemetry-destinations-2026-08-11"`

  - `"webhooks-2026-10-07"`

  - `"admin-user-sign-out-2026-10-08"`

  - `"message-threads-2026-08-12"`

  - `"analytics-usage-cost-2026-08-24"`

  - `"experimental-claude-tag-2026-10-21"`

  - `"admin-ip-allowlist-2026-10-22"`

  - `"ce-claude-code-managed-settings-2026-10-06"`

  - `"ce-connectors-2026-09-16"`

  - `"ce-project-tags-2026-10-09"`

  - `"efs-2026-10-01"`

  - `"google-managed-data-controls-2026-09-01"`

  - `"mcp-client-2026-11-21"`

  - `"platform-efs-attestation-2026-11-05"`

  - `"resumption-2026-10-08"`

  - `"thinking-display-titles-2026-12-01"`

  - `"user-profiles-billing-2026-10-01"`

#### Returns

- `BetaDeletedClaudeCodeRBACGroupManagedSettings object`

  - `type: "claude_code_rbac_group_managed_settings_deleted"`

    Always `claude_code_rbac_group_managed_settings_deleted`.

    default: claude_code_rbac_group_managed_settings_deleted

  - `rbac_group_id: string`

    The RBAC Group's ID, prefixed `rbac_group_`.

#### Errors

Any method can also return the general [HTTP errors](https://platform.claude.com/docs/en/api/errors?sdk=http).

Each code below is the value of `error.details.error_code` in the response body.

- `cmek_key_disabled` (HTTP status 400)

  The workspace's customer-managed encryption key is disabled or revoked. Re-enable the key, then retry.

- `settings_history_limit_exceeded` (HTTP status 400)

  The organization has reached its settings history limit, a cap on stored versions of its settings documents. Nothing in the API or claude.ai lowers the count, so contact support. Creating or deleting group settings, creating or clearing the default settings, and reordering are refused. Changing the mode still works, unless it would copy the organization settings into a new default.

- `sandbox_egress_restricted` (HTTP status 403)

  The request came from a Claude sandbox with restricted network access, which is not allowed to make this request. Send it from outside the sandbox, or from a sandbox with unrestricted network access.

- `rbac_group_managed_settings_not_found` (HTTP status 404)

  This RBAC Group has no Claude Code managed settings.

#### Example

```bash
curl https://api.anthropic.com/v1/organizations/claude_code/managed_settings/rbac_groups/$RBAC_GROUP_ID \
    -X DELETE \
    -H 'anthropic-version: 2026-10-21' \
    -H 'anthropic-beta: ce-claude-code-managed-settings-2026-10-06' \
    -H "Authorization: Bearer $ANTHROPIC_API_KEY"
```

##### Response (200)

```json
{
  "rbac_group_id": "rbac_group_012rppKaSVsmTo6NqRDXQXNF",
  "type": "claude_code_rbac_group_managed_settings_deleted"
}
```

## Managed Settings › RBAC Group Default

### Get RBAC Group Default Claude Code Managed Settings

**GET** `/v1/organizations/claude_code/managed_settings/rbac_group_default`

Retrieve the default Claude Code managed settings, which members who belong to no RBAC Group in `rbac_group_order` receive in `rbac_groups` mode.

**Accepted credentials:** an organization-level Admin API key with the `read:claude_code_managed_settings` scope.

Every request must include the beta header `anthropic-beta: ce-claude-code-managed-settings-2026-10-06`. A request without it, or from an organization not enabled for this beta, returns `404`. The Claude Code Managed Settings API is in beta and is available to Claude Enterprise organizations only.

#### Headers

- `"anthropic-version": optional string`

  The version of the Claude API you want to use.

  Read more about versioning and our version history [here](https://platform.claude.com/docs/en/api/versioning?sdk=http).

- `"anthropic-beta": array of AnthropicBeta`

  This endpoint is in beta: requests must send `ce-claude-code-managed-settings-2026-10-06` in this header.

  - `string`

  - `"computer-use-2024-10-22"`

  - `"computer-use-2025-01-24"`

  - `"output-128k-2025-02-19"`

  - `"mcp-client-2025-04-04"`

  - `"mcp-client-2025-11-20"`

  - `"dev-full-thinking-2025-05-14"`

  - `"interleaved-thinking-2025-05-14"`

  - `"code-execution-2025-05-22"`

  - `"context-1m-2025-08-07"`

  - `"context-management-2025-06-27"`

  - `"model-context-window-exceeded-2025-08-26"`

  - `"fast-mode-2026-02-01"`

  - `"output-300k-2026-03-24"`

  - `"user-profiles-2026-03-24"`

  - `"user-profiles-2026-08-18"`

  - `"user-profiles-2026-09-04"`

  - `"advisor-tool-2026-03-01"`

  - `"managed-agents-2026-04-01"`

  - `"dreaming-2026-04-21"`

  - `"thinking-token-count-2026-05-13"`

  - `"server-side-fallback-2026-06-01"`

  - `"server-side-fallback-2026-07-01"`

  - `"fallback-credit-2026-06-01"`

  - `"fallback-credit-2026-07-01"`

  - `"agent-memory-2026-07-22"`

  - `"mid-conversation-tool-changes-2026-07-01"`

  - `"compact-2026-01-12"`

  - `"computer-use-2025-11-24"`

  - `"mcp-tunnels-2026-06-22"`

  - `"structured-outputs-2025-11-13"`

  - `"task-budgets-2026-03-13"`

  - `"thinking-display-updates-2026-08-18"`

  - `"mid-conversation-output-config-2026-07-01"`

  - `"thinking-binding-controls-2026-08-01"`

  - `"mid-conversation-system-clear-at-2026-08-21"`

  - `"compact-2026-09-04"`

  - `"inline-tools-2026-09-15"`

  - `"mcp-client-2026-09-15"`

  - `"ce-plugins-2026-09-01"`

  - `"spend-limit-reads-2026-09-26"`

  - `"telemetry-destinations-2026-08-11"`

  - `"webhooks-2026-10-07"`

  - `"admin-user-sign-out-2026-10-08"`

  - `"message-threads-2026-08-12"`

  - `"analytics-usage-cost-2026-08-24"`

  - `"experimental-claude-tag-2026-10-21"`

  - `"admin-ip-allowlist-2026-10-22"`

  - `"ce-claude-code-managed-settings-2026-10-06"`

  - `"ce-connectors-2026-09-16"`

  - `"ce-project-tags-2026-10-09"`

  - `"efs-2026-10-01"`

  - `"google-managed-data-controls-2026-09-01"`

  - `"mcp-client-2026-11-21"`

  - `"platform-efs-attestation-2026-11-05"`

  - `"resumption-2026-10-08"`

  - `"thinking-display-titles-2026-12-01"`

  - `"user-profiles-billing-2026-10-01"`

#### Returns

- `BetaClaudeCodeRBACGroupDefaultManagedSettings object`

  - `type: "claude_code_rbac_group_default_managed_settings"`

    Always `claude_code_rbac_group_default_managed_settings`.

    default: claude_code_rbac_group_default_managed_settings

  - `settings: map[unknown] or null`

    The default settings document, or `null` if none are set or the document can no longer be read. To tell these apart, `updated_at` is `null` only when none are set. An unreadable document stays `null` until it is replaced.

  - `updated_at: string or null`

    When the default settings last changed, in RFC 3339 format, or `null` if none are set.

    format: date-time

#### Errors

Any method can also return the general [HTTP errors](https://platform.claude.com/docs/en/api/errors?sdk=http).

Each code below is the value of `error.details.error_code` in the response body.

- `cmek_feature_unsupported` (HTTP status 400)

  This stored settings document currently cannot be read or replaced. Contact support, or, if you no longer need these settings, delete the group's settings or clear the default.

- `cmek_key_disabled` (HTTP status 400)

  The workspace's customer-managed encryption key is disabled or revoked. Re-enable the key, then retry.

#### Example

```bash
curl https://api.anthropic.com/v1/organizations/claude_code/managed_settings/rbac_group_default \
    -H 'anthropic-version: 2026-10-21' \
    -H 'anthropic-beta: ce-claude-code-managed-settings-2026-10-06' \
    -H "Authorization: Bearer $ANTHROPIC_API_KEY"
```

##### Response (200)

```json
{
  "settings": {
    "foo": "bar"
  },
  "type": "claude_code_rbac_group_default_managed_settings",
  "updated_at": "2019-12-27T18:11:19.117Z"
}
```

### Update RBAC Group Default Claude Code Managed Settings

**POST** `/v1/organizations/claude_code/managed_settings/rbac_group_default`

Set or replace the default Claude Code managed settings, or clear them with `null`.

**Accepted credentials:** an organization-level Admin API key with the `write:claude_code_managed_settings` scope.

Every request must include the beta header `anthropic-beta: ce-claude-code-managed-settings-2026-10-06`. A request without it, or from an organization not enabled for this beta, returns `404`. The Claude Code Managed Settings API is in beta and is available to Claude Enterprise organizations only.

A write that returns `503` may have applied. Retrying it is safe.

#### Headers

- `"anthropic-version": optional string`

  The version of the Claude API you want to use.

  Read more about versioning and our version history [here](https://platform.claude.com/docs/en/api/versioning?sdk=http).

- `"anthropic-beta": array of AnthropicBeta`

  This endpoint is in beta: requests must send `ce-claude-code-managed-settings-2026-10-06` in this header.

  - `string`

  - `"computer-use-2024-10-22"`

  - `"computer-use-2025-01-24"`

  - `"output-128k-2025-02-19"`

  - `"mcp-client-2025-04-04"`

  - `"mcp-client-2025-11-20"`

  - `"dev-full-thinking-2025-05-14"`

  - `"interleaved-thinking-2025-05-14"`

  - `"code-execution-2025-05-22"`

  - `"context-1m-2025-08-07"`

  - `"context-management-2025-06-27"`

  - `"model-context-window-exceeded-2025-08-26"`

  - `"fast-mode-2026-02-01"`

  - `"output-300k-2026-03-24"`

  - `"user-profiles-2026-03-24"`

  - `"user-profiles-2026-08-18"`

  - `"user-profiles-2026-09-04"`

  - `"advisor-tool-2026-03-01"`

  - `"managed-agents-2026-04-01"`

  - `"dreaming-2026-04-21"`

  - `"thinking-token-count-2026-05-13"`

  - `"server-side-fallback-2026-06-01"`

  - `"server-side-fallback-2026-07-01"`

  - `"fallback-credit-2026-06-01"`

  - `"fallback-credit-2026-07-01"`

  - `"agent-memory-2026-07-22"`

  - `"mid-conversation-tool-changes-2026-07-01"`

  - `"compact-2026-01-12"`

  - `"computer-use-2025-11-24"`

  - `"mcp-tunnels-2026-06-22"`

  - `"structured-outputs-2025-11-13"`

  - `"task-budgets-2026-03-13"`

  - `"thinking-display-updates-2026-08-18"`

  - `"mid-conversation-output-config-2026-07-01"`

  - `"thinking-binding-controls-2026-08-01"`

  - `"mid-conversation-system-clear-at-2026-08-21"`

  - `"compact-2026-09-04"`

  - `"inline-tools-2026-09-15"`

  - `"mcp-client-2026-09-15"`

  - `"ce-plugins-2026-09-01"`

  - `"spend-limit-reads-2026-09-26"`

  - `"telemetry-destinations-2026-08-11"`

  - `"webhooks-2026-10-07"`

  - `"admin-user-sign-out-2026-10-08"`

  - `"message-threads-2026-08-12"`

  - `"analytics-usage-cost-2026-08-24"`

  - `"experimental-claude-tag-2026-10-21"`

  - `"admin-ip-allowlist-2026-10-22"`

  - `"ce-claude-code-managed-settings-2026-10-06"`

  - `"ce-connectors-2026-09-16"`

  - `"ce-project-tags-2026-10-09"`

  - `"efs-2026-10-01"`

  - `"google-managed-data-controls-2026-09-01"`

  - `"mcp-client-2026-11-21"`

  - `"platform-efs-attestation-2026-11-05"`

  - `"resumption-2026-10-08"`

  - `"thinking-display-titles-2026-12-01"`

  - `"user-profiles-billing-2026-10-01"`

#### Body parameters

- `settings: map[unknown] or null`

  The whole settings document, a JSON object of Claude Code managed settings. It replaces any stored document, or `null` clears the default settings. At most 1 MiB, measured as compact JSON with non-ASCII characters written as Unicode escapes.

#### Returns

- `BetaClaudeCodeRBACGroupDefaultManagedSettings object`

  - `type: "claude_code_rbac_group_default_managed_settings"`

    Always `claude_code_rbac_group_default_managed_settings`.

    default: claude_code_rbac_group_default_managed_settings

  - `settings: map[unknown] or null`

    The default settings document, or `null` if none are set or the document can no longer be read. To tell these apart, `updated_at` is `null` only when none are set. An unreadable document stays `null` until it is replaced.

  - `updated_at: string or null`

    When the default settings last changed, in RFC 3339 format, or `null` if none are set.

    format: date-time

#### Errors

Any method can also return the general [HTTP errors](https://platform.claude.com/docs/en/api/errors?sdk=http).

Each code below is the value of `error.details.error_code` in the response body.

- `cmek_feature_unsupported` (HTTP status 400)

  This stored settings document currently cannot be read or replaced. Contact support, or, if you no longer need these settings, delete the group's settings or clear the default.

- `cmek_key_disabled` (HTTP status 400)

  The workspace's customer-managed encryption key is disabled or revoked. Re-enable the key, then retry.

- `request_body_timeout` (HTTP status 400)

  The request body did not finish arriving in time, so nothing was done. Send a smaller body, or send it over a faster connection.

- `settings_document_limit_exceeded` (HTTP status 400)

  The organization has reached its limit of settings documents, counting unused ones. An owner can remove unused documents in claude.ai. Deleting a group's settings or clearing the default settings also frees a document, if nothing else uses it. None of these works once the organization has also reached its settings history limit.

- `settings_history_limit_exceeded` (HTTP status 400)

  The organization has reached its settings history limit, a cap on stored versions of its settings documents. Nothing in the API or claude.ai lowers the count, so contact support. Creating or deleting group settings, creating or clearing the default settings, and reordering are refused. Changing the mode still works, unless it would copy the organization settings into a new default.

- `sandbox_egress_restricted` (HTTP status 403)

  The request came from a Claude sandbox with restricted network access, which is not allowed to make this request. Send it from outside the sandbox, or from a sandbox with unrestricted network access.

#### Example

```bash
curl https://api.anthropic.com/v1/organizations/claude_code/managed_settings/rbac_group_default \
    -H 'Content-Type: application/json' \
    -H 'anthropic-version: 2026-10-21' \
    -H 'anthropic-beta: ce-claude-code-managed-settings-2026-10-06' \
    -H "Authorization: Bearer $ANTHROPIC_API_KEY" \
    -d '{
          "settings": {
            "permissions": {
              "deny": [
                "Read(./.env)"
              ]
            }
          }
        }'
```

##### Response (200)

```json
{
  "settings": {
    "foo": "bar"
  },
  "type": "claude_code_rbac_group_default_managed_settings",
  "updated_at": "2019-12-27T18:11:19.117Z"
}
```