---
title: MCP Tunnels
url: https://platform.claude.com/docs/en/api/beta/organization/mcp_tunnels
---

# MCP Tunnels

## List Tunnels

**GET** `/v1/organizations/tunnels`

**Deprecated**

**Deprecated.** This Admin API endpoint is superseded by `/v1/tunnels` on the Claude API and will be removed after a migration window. New integrations should use [`/v1/tunnels`](https://platform.claude.com/docs/en/api/beta/tunnels?sdk=http) with the `anthropic-beta: mcp-tunnels-2026-06-22` header and a WIF token carrying the `workspace:manage_tunnels` scope. Existing integrations continue to work with the `mcp-tunnels-2026-05-19` header and `org:manage_tunnels` scope during the migration window.

List the organization's tunnels.

Results span the caller's organization, ordered by creation time
(newest first). Use `workspace_id` to filter to a single workspace;
archived tunnels are excluded unless `include_archived` is set.

### Query parameters

- `include_archived: optional boolean`

  Include archived tunnels in the results. Archived tunnels are excluded by
  default.

  default: false

- `limit: optional number`

  Maximum number of tunnels to return in a single page.

  default: 20, minimum: 1, maximum: 1000

- `page: optional string`

  Opaque pagination cursor from a previous response's `next_page`. Omit to
  fetch the first page.

- `workspace_id: optional string`

  Return only tunnels in this Workspace. Accepts a `wrkspc_`-prefixed
  Workspace ID; omit to list tunnels across all Workspaces.

### Headers

- `"anthropic-version": optional string`

  The version of the Claude API you want to use.

  Read more about versioning and our version history [here](https://platform.claude.com/docs/en/api/versioning?sdk=http).

- `"anthropic-beta": array of AnthropicBeta`

  This endpoint is in beta: requests must send `mcp-tunnels-2026-05-19` in this header.

  - `string`

  - `"computer-use-2024-10-22"`

  - `"computer-use-2025-01-24"`

  - `"output-128k-2025-02-19"`

  - `"mcp-client-2025-04-04"`

  - `"mcp-client-2025-11-20"`

  - `"dev-full-thinking-2025-05-14"`

  - `"interleaved-thinking-2025-05-14"`

  - `"code-execution-2025-05-22"`

  - `"context-1m-2025-08-07"`

  - `"context-management-2025-06-27"`

  - `"model-context-window-exceeded-2025-08-26"`

  - `"fast-mode-2026-02-01"`

  - `"output-300k-2026-03-24"`

  - `"user-profiles-2026-03-24"`

  - `"user-profiles-2026-08-18"`

  - `"user-profiles-2026-09-04"`

  - `"advisor-tool-2026-03-01"`

  - `"managed-agents-2026-04-01"`

  - `"dreaming-2026-04-21"`

  - `"thinking-token-count-2026-05-13"`

  - `"server-side-fallback-2026-06-01"`

  - `"server-side-fallback-2026-07-01"`

  - `"fallback-credit-2026-06-01"`

  - `"fallback-credit-2026-07-01"`

  - `"agent-memory-2026-07-22"`

  - `"mid-conversation-tool-changes-2026-07-01"`

  - `"compact-2026-01-12"`

  - `"computer-use-2025-11-24"`

  - `"mcp-tunnels-2026-06-22"`

  - `"structured-outputs-2025-11-13"`

  - `"task-budgets-2026-03-13"`

  - `"thinking-display-updates-2026-08-18"`

  - `"mid-conversation-output-config-2026-07-01"`

  - `"thinking-binding-controls-2026-08-01"`

  - `"mid-conversation-system-clear-at-2026-08-21"`

  - `"compact-2026-09-04"`

  - `"inline-tools-2026-09-15"`

  - `"mcp-client-2026-09-15"`

  - `"ce-plugins-2026-09-01"`

  - `"spend-limit-reads-2026-09-26"`

  - `"telemetry-destinations-2026-08-11"`

  - `"webhooks-2026-10-07"`

  - `"admin-user-sign-out-2026-10-08"`

  - `"message-threads-2026-08-12"`

  - `"analytics-usage-cost-2026-08-24"`

  - `"experimental-claude-tag-2026-10-21"`

  - `"admin-ip-allowlist-2026-10-22"`

  - `"ce-claude-code-managed-settings-2026-10-06"`

  - `"ce-connectors-2026-09-16"`

  - `"ce-project-tags-2026-10-09"`

  - `"efs-2026-10-01"`

  - `"google-managed-data-controls-2026-09-01"`

  - `"mcp-client-2026-11-21"`

  - `"platform-efs-attestation-2026-11-05"`

  - `"resumption-2026-10-08"`

  - `"thinking-display-titles-2026-12-01"`

  - `"user-profiles-billing-2026-10-01"`

### Returns

- `data: array of BetaOrganizationTunnel`

  - `type: "tunnel"`

    Object type. Always `tunnel` for Tunnels.

    default: tunnel

  - `id: string`

    ID of the Tunnel.

  - `archived_at: string or null`

    RFC 3339 datetime string indicating when the Tunnel was archived, or
    `null` if it is not archived.

    format: date-time

  - `created_at: string`

    RFC 3339 datetime string indicating when the Tunnel was created.

    format: date-time

  - `display_name: string or null`

    Human-readable name for the Tunnel (1–255 characters), or `null` if unset or
    withheld.

  - `domain: string`

    Anthropic-assigned hostname for the Tunnel. MCP server URLs whose host is a
    subdomain of this value are routed through the Tunnel. Globally unique and
    never reused, even after the Tunnel is archived.

  - `workspace_id: string or null`

    ID of the Workspace this Tunnel belongs to. May be `null` for a Tunnel in
    the default Workspace. A Tunnel never moves to another Workspace.

- `next_page: string or null`

  Opaque cursor for the next page, or `null` if there are no more results.

### Errors

Any method can also return the general [HTTP errors](https://platform.claude.com/docs/en/api/errors?sdk=http).

Each code below is the value of `error.details.error_code` in the response body.

- `sandbox_egress_restricted` (HTTP status 403)

  The request came from a Claude sandbox with restricted network access, which is not allowed to make this request. Send it from outside the sandbox, or from a sandbox with unrestricted network access.

### Example

```bash
curl https://api.anthropic.com/v1/organizations/tunnels \
    -H 'anthropic-version: 2026-10-21' \
    -H 'anthropic-beta: mcp-tunnels-2026-05-19' \
    -H "Authorization: Bearer $ANTHROPIC_API_KEY"
```

#### Response (200)

```json
{
  "data": [
    {
      "id": "tnl_01Hx9Kp2RtQvMn3sWbYdLcF8",
      "archived_at": "2024-11-01T23:59:27.427722Z",
      "created_at": "2024-10-30T23:58:27.427722Z",
      "display_name": "Production",
      "domain": "a1b2c3d4.tunnel.anthropic.com",
      "type": "tunnel",
      "workspace_id": "wrkspc_01AbCdEfGhJkLmNpQrStUvWx"
    }
  ],
  "next_page": "page_MjAyNS0wNS0xNFQwMDowMDowMFo="
}
```

## Get Tunnel

**GET** `/v1/organizations/tunnels/{tunnel_id}`

**Deprecated**

**Deprecated.** This Admin API endpoint is superseded by `/v1/tunnels` on the Claude API and will be removed after a migration window. New integrations should use [`/v1/tunnels`](https://platform.claude.com/docs/en/api/beta/tunnels?sdk=http) with the `anthropic-beta: mcp-tunnels-2026-06-22` header and a WIF token carrying the `workspace:manage_tunnels` scope. Existing integrations continue to work with the `mcp-tunnels-2026-05-19` header and `org:manage_tunnels` scope during the migration window.

Retrieve a single tunnel in the caller's organization by ID.

### Path parameters

- `tunnel_id: string`

  ID of the Tunnel.

### Headers

- `"anthropic-version": optional string`

  The version of the Claude API you want to use.

  Read more about versioning and our version history [here](https://platform.claude.com/docs/en/api/versioning?sdk=http).

- `"anthropic-beta": array of AnthropicBeta`

  This endpoint is in beta: requests must send `mcp-tunnels-2026-05-19` in this header.

  - `string`

  - `"computer-use-2024-10-22"`

  - `"computer-use-2025-01-24"`

  - `"output-128k-2025-02-19"`

  - `"mcp-client-2025-04-04"`

  - `"mcp-client-2025-11-20"`

  - `"dev-full-thinking-2025-05-14"`

  - `"interleaved-thinking-2025-05-14"`

  - `"code-execution-2025-05-22"`

  - `"context-1m-2025-08-07"`

  - `"context-management-2025-06-27"`

  - `"model-context-window-exceeded-2025-08-26"`

  - `"fast-mode-2026-02-01"`

  - `"output-300k-2026-03-24"`

  - `"user-profiles-2026-03-24"`

  - `"user-profiles-2026-08-18"`

  - `"user-profiles-2026-09-04"`

  - `"advisor-tool-2026-03-01"`

  - `"managed-agents-2026-04-01"`

  - `"dreaming-2026-04-21"`

  - `"thinking-token-count-2026-05-13"`

  - `"server-side-fallback-2026-06-01"`

  - `"server-side-fallback-2026-07-01"`

  - `"fallback-credit-2026-06-01"`

  - `"fallback-credit-2026-07-01"`

  - `"agent-memory-2026-07-22"`

  - `"mid-conversation-tool-changes-2026-07-01"`

  - `"compact-2026-01-12"`

  - `"computer-use-2025-11-24"`

  - `"mcp-tunnels-2026-06-22"`

  - `"structured-outputs-2025-11-13"`

  - `"task-budgets-2026-03-13"`

  - `"thinking-display-updates-2026-08-18"`

  - `"mid-conversation-output-config-2026-07-01"`

  - `"thinking-binding-controls-2026-08-01"`

  - `"mid-conversation-system-clear-at-2026-08-21"`

  - `"compact-2026-09-04"`

  - `"inline-tools-2026-09-15"`

  - `"mcp-client-2026-09-15"`

  - `"ce-plugins-2026-09-01"`

  - `"spend-limit-reads-2026-09-26"`

  - `"telemetry-destinations-2026-08-11"`

  - `"webhooks-2026-10-07"`

  - `"admin-user-sign-out-2026-10-08"`

  - `"message-threads-2026-08-12"`

  - `"analytics-usage-cost-2026-08-24"`

  - `"experimental-claude-tag-2026-10-21"`

  - `"admin-ip-allowlist-2026-10-22"`

  - `"ce-claude-code-managed-settings-2026-10-06"`

  - `"ce-connectors-2026-09-16"`

  - `"ce-project-tags-2026-10-09"`

  - `"efs-2026-10-01"`

  - `"google-managed-data-controls-2026-09-01"`

  - `"mcp-client-2026-11-21"`

  - `"platform-efs-attestation-2026-11-05"`

  - `"resumption-2026-10-08"`

  - `"thinking-display-titles-2026-12-01"`

  - `"user-profiles-billing-2026-10-01"`

### Returns

- `BetaOrganizationTunnel object`

  - `type: "tunnel"`

    Object type. Always `tunnel` for Tunnels.

    default: tunnel

  - `id: string`

    ID of the Tunnel.

  - `archived_at: string or null`

    RFC 3339 datetime string indicating when the Tunnel was archived, or
    `null` if it is not archived.

    format: date-time

  - `created_at: string`

    RFC 3339 datetime string indicating when the Tunnel was created.

    format: date-time

  - `display_name: string or null`

    Human-readable name for the Tunnel (1–255 characters), or `null` if unset or
    withheld.

  - `domain: string`

    Anthropic-assigned hostname for the Tunnel. MCP server URLs whose host is a
    subdomain of this value are routed through the Tunnel. Globally unique and
    never reused, even after the Tunnel is archived.

  - `workspace_id: string or null`

    ID of the Workspace this Tunnel belongs to. May be `null` for a Tunnel in
    the default Workspace. A Tunnel never moves to another Workspace.

### Errors

Any method can also return the general [HTTP errors](https://platform.claude.com/docs/en/api/errors?sdk=http).

Each code below is the value of `error.details.error_code` in the response body.

- `sandbox_egress_restricted` (HTTP status 403)

  The request came from a Claude sandbox with restricted network access, which is not allowed to make this request. Send it from outside the sandbox, or from a sandbox with unrestricted network access.

### Example

```bash
curl https://api.anthropic.com/v1/organizations/tunnels/$TUNNEL_ID \
    -H 'anthropic-version: 2026-10-21' \
    -H 'anthropic-beta: mcp-tunnels-2026-05-19' \
    -H "Authorization: Bearer $ANTHROPIC_API_KEY"
```

#### Response (200)

```json
{
  "id": "tnl_01Hx9Kp2RtQvMn3sWbYdLcF8",
  "archived_at": "2024-11-01T23:59:27.427722Z",
  "created_at": "2024-10-30T23:58:27.427722Z",
  "display_name": "Production",
  "domain": "a1b2c3d4.tunnel.anthropic.com",
  "type": "tunnel",
  "workspace_id": "wrkspc_01AbCdEfGhJkLmNpQrStUvWx"
}
```

## Archive Tunnel

**POST** `/v1/organizations/tunnels/{tunnel_id}/archive`

**Deprecated**

**Deprecated.** This Admin API endpoint is superseded by `/v1/tunnels` on the Claude API and will be removed after a migration window. New integrations should use [`/v1/tunnels`](https://platform.claude.com/docs/en/api/beta/tunnels?sdk=http) with the `anthropic-beta: mcp-tunnels-2026-06-22` header and a WIF token carrying the `workspace:manage_tunnels` scope. Existing integrations continue to work with the `mcp-tunnels-2026-05-19` header and `org:manage_tunnels` scope during the migration window.

Archive a tunnel. Archival is irreversible.

Every non-archived certificate on the tunnel is archived in the same
operation, the hostname is retired and never re-allocated, and the
tunnel token is invalidated. Retrying against an already-archived
tunnel changes nothing and returns the tunnel.

### Path parameters

- `tunnel_id: string`

  ID of the Tunnel.

### Headers

- `"anthropic-version": optional string`

  The version of the Claude API you want to use.

  Read more about versioning and our version history [here](https://platform.claude.com/docs/en/api/versioning?sdk=http).

- `"anthropic-beta": array of AnthropicBeta`

  This endpoint is in beta: requests must send `mcp-tunnels-2026-05-19` in this header.

  - `string`

  - `"computer-use-2024-10-22"`

  - `"computer-use-2025-01-24"`

  - `"output-128k-2025-02-19"`

  - `"mcp-client-2025-04-04"`

  - `"mcp-client-2025-11-20"`

  - `"dev-full-thinking-2025-05-14"`

  - `"interleaved-thinking-2025-05-14"`

  - `"code-execution-2025-05-22"`

  - `"context-1m-2025-08-07"`

  - `"context-management-2025-06-27"`

  - `"model-context-window-exceeded-2025-08-26"`

  - `"fast-mode-2026-02-01"`

  - `"output-300k-2026-03-24"`

  - `"user-profiles-2026-03-24"`

  - `"user-profiles-2026-08-18"`

  - `"user-profiles-2026-09-04"`

  - `"advisor-tool-2026-03-01"`

  - `"managed-agents-2026-04-01"`

  - `"dreaming-2026-04-21"`

  - `"thinking-token-count-2026-05-13"`

  - `"server-side-fallback-2026-06-01"`

  - `"server-side-fallback-2026-07-01"`

  - `"fallback-credit-2026-06-01"`

  - `"fallback-credit-2026-07-01"`

  - `"agent-memory-2026-07-22"`

  - `"mid-conversation-tool-changes-2026-07-01"`

  - `"compact-2026-01-12"`

  - `"computer-use-2025-11-24"`

  - `"mcp-tunnels-2026-06-22"`

  - `"structured-outputs-2025-11-13"`

  - `"task-budgets-2026-03-13"`

  - `"thinking-display-updates-2026-08-18"`

  - `"mid-conversation-output-config-2026-07-01"`

  - `"thinking-binding-controls-2026-08-01"`

  - `"mid-conversation-system-clear-at-2026-08-21"`

  - `"compact-2026-09-04"`

  - `"inline-tools-2026-09-15"`

  - `"mcp-client-2026-09-15"`

  - `"ce-plugins-2026-09-01"`

  - `"spend-limit-reads-2026-09-26"`

  - `"telemetry-destinations-2026-08-11"`

  - `"webhooks-2026-10-07"`

  - `"admin-user-sign-out-2026-10-08"`

  - `"message-threads-2026-08-12"`

  - `"analytics-usage-cost-2026-08-24"`

  - `"experimental-claude-tag-2026-10-21"`

  - `"admin-ip-allowlist-2026-10-22"`

  - `"ce-claude-code-managed-settings-2026-10-06"`

  - `"ce-connectors-2026-09-16"`

  - `"ce-project-tags-2026-10-09"`

  - `"efs-2026-10-01"`

  - `"google-managed-data-controls-2026-09-01"`

  - `"mcp-client-2026-11-21"`

  - `"platform-efs-attestation-2026-11-05"`

  - `"resumption-2026-10-08"`

  - `"thinking-display-titles-2026-12-01"`

  - `"user-profiles-billing-2026-10-01"`

### Returns

- `BetaOrganizationTunnel object`

  - `type: "tunnel"`

    Object type. Always `tunnel` for Tunnels.

    default: tunnel

  - `id: string`

    ID of the Tunnel.

  - `archived_at: string or null`

    RFC 3339 datetime string indicating when the Tunnel was archived, or
    `null` if it is not archived.

    format: date-time

  - `created_at: string`

    RFC 3339 datetime string indicating when the Tunnel was created.

    format: date-time

  - `display_name: string or null`

    Human-readable name for the Tunnel (1–255 characters), or `null` if unset or
    withheld.

  - `domain: string`

    Anthropic-assigned hostname for the Tunnel. MCP server URLs whose host is a
    subdomain of this value are routed through the Tunnel. Globally unique and
    never reused, even after the Tunnel is archived.

  - `workspace_id: string or null`

    ID of the Workspace this Tunnel belongs to. May be `null` for a Tunnel in
    the default Workspace. A Tunnel never moves to another Workspace.

### Errors

Any method can also return the general [HTTP errors](https://platform.claude.com/docs/en/api/errors?sdk=http).

Each code below is the value of `error.details.error_code` in the response body.

- `sandbox_egress_restricted` (HTTP status 403)

  The request came from a Claude sandbox with restricted network access, which is not allowed to make this request. Send it from outside the sandbox, or from a sandbox with unrestricted network access.

### Example

```bash
curl https://api.anthropic.com/v1/organizations/tunnels/$TUNNEL_ID/archive \
    -X POST \
    -H 'Content-Length: 0' \
    -H 'anthropic-version: 2026-10-21' \
    -H 'anthropic-beta: mcp-tunnels-2026-05-19' \
    -H "Authorization: Bearer $ANTHROPIC_API_KEY"
```

#### Response (200)

```json
{
  "id": "tnl_01Hx9Kp2RtQvMn3sWbYdLcF8",
  "archived_at": "2024-11-01T23:59:27.427722Z",
  "created_at": "2024-10-30T23:58:27.427722Z",
  "display_name": "Production",
  "domain": "a1b2c3d4.tunnel.anthropic.com",
  "type": "tunnel",
  "workspace_id": "wrkspc_01AbCdEfGhJkLmNpQrStUvWx"
}
```

## Reveal Tunnel Token

**POST** `/v1/organizations/tunnels/{tunnel_id}/reveal_token`

**Deprecated**

**Deprecated.** This Admin API endpoint is superseded by `/v1/tunnels` on the Claude API and will be removed after a migration window. New integrations should use [`/v1/tunnels`](https://platform.claude.com/docs/en/api/beta/tunnels?sdk=http) with the `anthropic-beta: mcp-tunnels-2026-06-22` header and a WIF token carrying the `workspace:manage_tunnels` scope. Existing integrations continue to work with the `mcp-tunnels-2026-05-19` header and `org:manage_tunnels` scope during the migration window.

Return the tunnel's current connection token.

The value is fetched live on each call; Anthropic does not store it.
Repeated calls return the same value until the token is rotated.
Exposed as `POST` so the token does not appear in intermediary
access logs.

### Path parameters

- `tunnel_id: string`

  ID of the Tunnel.

### Headers

- `"anthropic-version": optional string`

  The version of the Claude API you want to use.

  Read more about versioning and our version history [here](https://platform.claude.com/docs/en/api/versioning?sdk=http).

- `"anthropic-beta": array of AnthropicBeta`

  This endpoint is in beta: requests must send `mcp-tunnels-2026-05-19` in this header.

  - `string`

  - `"computer-use-2024-10-22"`

  - `"computer-use-2025-01-24"`

  - `"output-128k-2025-02-19"`

  - `"mcp-client-2025-04-04"`

  - `"mcp-client-2025-11-20"`

  - `"dev-full-thinking-2025-05-14"`

  - `"interleaved-thinking-2025-05-14"`

  - `"code-execution-2025-05-22"`

  - `"context-1m-2025-08-07"`

  - `"context-management-2025-06-27"`

  - `"model-context-window-exceeded-2025-08-26"`

  - `"fast-mode-2026-02-01"`

  - `"output-300k-2026-03-24"`

  - `"user-profiles-2026-03-24"`

  - `"user-profiles-2026-08-18"`

  - `"user-profiles-2026-09-04"`

  - `"advisor-tool-2026-03-01"`

  - `"managed-agents-2026-04-01"`

  - `"dreaming-2026-04-21"`

  - `"thinking-token-count-2026-05-13"`

  - `"server-side-fallback-2026-06-01"`

  - `"server-side-fallback-2026-07-01"`

  - `"fallback-credit-2026-06-01"`

  - `"fallback-credit-2026-07-01"`

  - `"agent-memory-2026-07-22"`

  - `"mid-conversation-tool-changes-2026-07-01"`

  - `"compact-2026-01-12"`

  - `"computer-use-2025-11-24"`

  - `"mcp-tunnels-2026-06-22"`

  - `"structured-outputs-2025-11-13"`

  - `"task-budgets-2026-03-13"`

  - `"thinking-display-updates-2026-08-18"`

  - `"mid-conversation-output-config-2026-07-01"`

  - `"thinking-binding-controls-2026-08-01"`

  - `"mid-conversation-system-clear-at-2026-08-21"`

  - `"compact-2026-09-04"`

  - `"inline-tools-2026-09-15"`

  - `"mcp-client-2026-09-15"`

  - `"ce-plugins-2026-09-01"`

  - `"spend-limit-reads-2026-09-26"`

  - `"telemetry-destinations-2026-08-11"`

  - `"webhooks-2026-10-07"`

  - `"admin-user-sign-out-2026-10-08"`

  - `"message-threads-2026-08-12"`

  - `"analytics-usage-cost-2026-08-24"`

  - `"experimental-claude-tag-2026-10-21"`

  - `"admin-ip-allowlist-2026-10-22"`

  - `"ce-claude-code-managed-settings-2026-10-06"`

  - `"ce-connectors-2026-09-16"`

  - `"ce-project-tags-2026-10-09"`

  - `"efs-2026-10-01"`

  - `"google-managed-data-controls-2026-09-01"`

  - `"mcp-client-2026-11-21"`

  - `"platform-efs-attestation-2026-11-05"`

  - `"resumption-2026-10-08"`

  - `"thinking-display-titles-2026-12-01"`

  - `"user-profiles-billing-2026-10-01"`

### Returns

- `BetaOrganizationTunnelToken object`

  - `type: "tunnel_token"`

    Object type. Always `tunnel_token` for Tunnel Tokens.

    default: tunnel_token

  - `id: string`

    Stable identifier for the current token value. Changes when the token is
    rotated.

  - `tunnel_token: string`

    The tunnel's connection token.

### Errors

Any method can also return the general [HTTP errors](https://platform.claude.com/docs/en/api/errors?sdk=http).

Each code below is the value of `error.details.error_code` in the response body.

- `sandbox_egress_restricted` (HTTP status 403)

  The request came from a Claude sandbox with restricted network access, which is not allowed to make this request. Send it from outside the sandbox, or from a sandbox with unrestricted network access.

### Example

```bash
curl https://api.anthropic.com/v1/organizations/tunnels/$TUNNEL_ID/reveal_token \
    -X POST \
    -H 'Content-Length: 0' \
    -H 'anthropic-version: 2026-10-21' \
    -H 'anthropic-beta: mcp-tunnels-2026-05-19' \
    -H "Authorization: Bearer $ANTHROPIC_API_KEY"
```

#### Response (200)

```json
{
  "id": "ttkn_bb97000eaec162831399ca9b6684a4fdf5be49ace5683057b017aab5c87e19e0",
  "tunnel_token": "eyJhIjoiRVhBTVBMRSIsInQiOiJFWEFNUExFIiwicyI6IkVYQU1QTEUifQ==",
  "type": "tunnel_token"
}
```

## Rotate Tunnel Token

**POST** `/v1/organizations/tunnels/{tunnel_id}/rotate_token`

**Deprecated**

**Deprecated.** This Admin API endpoint is superseded by `/v1/tunnels` on the Claude API and will be removed after a migration window. New integrations should use [`/v1/tunnels`](https://platform.claude.com/docs/en/api/beta/tunnels?sdk=http) with the `anthropic-beta: mcp-tunnels-2026-06-22` header and a WIF token carrying the `workspace:manage_tunnels` scope. Existing integrations continue to work with the `mcp-tunnels-2026-05-19` header and `org:manage_tunnels` scope during the migration window.

Invalidate the tunnel's current token for new connections and return a fresh value.

Established connections are not severed by rotation; a connector
restarted after rotation must use the new value. An optional
`reason` is captured for operational context.

### Path parameters

- `tunnel_id: string`

  ID of the Tunnel.

### Headers

- `"anthropic-version": optional string`

  The version of the Claude API you want to use.

  Read more about versioning and our version history [here](https://platform.claude.com/docs/en/api/versioning?sdk=http).

- `"anthropic-beta": array of AnthropicBeta`

  This endpoint is in beta: requests must send `mcp-tunnels-2026-05-19` in this header.

  - `string`

  - `"computer-use-2024-10-22"`

  - `"computer-use-2025-01-24"`

  - `"output-128k-2025-02-19"`

  - `"mcp-client-2025-04-04"`

  - `"mcp-client-2025-11-20"`

  - `"dev-full-thinking-2025-05-14"`

  - `"interleaved-thinking-2025-05-14"`

  - `"code-execution-2025-05-22"`

  - `"context-1m-2025-08-07"`

  - `"context-management-2025-06-27"`

  - `"model-context-window-exceeded-2025-08-26"`

  - `"fast-mode-2026-02-01"`

  - `"output-300k-2026-03-24"`

  - `"user-profiles-2026-03-24"`

  - `"user-profiles-2026-08-18"`

  - `"user-profiles-2026-09-04"`

  - `"advisor-tool-2026-03-01"`

  - `"managed-agents-2026-04-01"`

  - `"dreaming-2026-04-21"`

  - `"thinking-token-count-2026-05-13"`

  - `"server-side-fallback-2026-06-01"`

  - `"server-side-fallback-2026-07-01"`

  - `"fallback-credit-2026-06-01"`

  - `"fallback-credit-2026-07-01"`

  - `"agent-memory-2026-07-22"`

  - `"mid-conversation-tool-changes-2026-07-01"`

  - `"compact-2026-01-12"`

  - `"computer-use-2025-11-24"`

  - `"mcp-tunnels-2026-06-22"`

  - `"structured-outputs-2025-11-13"`

  - `"task-budgets-2026-03-13"`

  - `"thinking-display-updates-2026-08-18"`

  - `"mid-conversation-output-config-2026-07-01"`

  - `"thinking-binding-controls-2026-08-01"`

  - `"mid-conversation-system-clear-at-2026-08-21"`

  - `"compact-2026-09-04"`

  - `"inline-tools-2026-09-15"`

  - `"mcp-client-2026-09-15"`

  - `"ce-plugins-2026-09-01"`

  - `"spend-limit-reads-2026-09-26"`

  - `"telemetry-destinations-2026-08-11"`

  - `"webhooks-2026-10-07"`

  - `"admin-user-sign-out-2026-10-08"`

  - `"message-threads-2026-08-12"`

  - `"analytics-usage-cost-2026-08-24"`

  - `"experimental-claude-tag-2026-10-21"`

  - `"admin-ip-allowlist-2026-10-22"`

  - `"ce-claude-code-managed-settings-2026-10-06"`

  - `"ce-connectors-2026-09-16"`

  - `"ce-project-tags-2026-10-09"`

  - `"efs-2026-10-01"`

  - `"google-managed-data-controls-2026-09-01"`

  - `"mcp-client-2026-11-21"`

  - `"platform-efs-attestation-2026-11-05"`

  - `"resumption-2026-10-08"`

  - `"thinking-display-titles-2026-12-01"`

  - `"user-profiles-billing-2026-10-01"`

### Body parameters

- `reason: optional string or null`

  Optional free-text reason for the rotation, recorded for audit.

  maxLength: 1024

### Returns

- `BetaOrganizationTunnelToken object`

  - `type: "tunnel_token"`

    Object type. Always `tunnel_token` for Tunnel Tokens.

    default: tunnel_token

  - `id: string`

    Stable identifier for the current token value. Changes when the token is
    rotated.

  - `tunnel_token: string`

    The tunnel's connection token.

### Errors

Any method can also return the general [HTTP errors](https://platform.claude.com/docs/en/api/errors?sdk=http).

Each code below is the value of `error.details.error_code` in the response body.

- `sandbox_egress_restricted` (HTTP status 403)

  The request came from a Claude sandbox with restricted network access, which is not allowed to make this request. Send it from outside the sandbox, or from a sandbox with unrestricted network access.

### Example

```bash
curl https://api.anthropic.com/v1/organizations/tunnels/$TUNNEL_ID/rotate_token \
    -X POST \
    -H 'anthropic-version: 2026-10-21' \
    -H 'anthropic-beta: mcp-tunnels-2026-05-19' \
    -H "Authorization: Bearer $ANTHROPIC_API_KEY"
```

#### Response (200)

```json
{
  "id": "ttkn_bb97000eaec162831399ca9b6684a4fdf5be49ace5683057b017aab5c87e19e0",
  "tunnel_token": "eyJhIjoiRVhBTVBMRSIsInQiOiJFWEFNUExFIiwicyI6IkVYQU1QTEUifQ==",
  "type": "tunnel_token"
}
```

## Domain types

### Beta Organization Tunnel

- `BetaOrganizationTunnel object`

  - `type: "tunnel"`

    Object type. Always `tunnel` for Tunnels.

    default: tunnel

  - `id: string`

    ID of the Tunnel.

  - `archived_at: string or null`

    RFC 3339 datetime string indicating when the Tunnel was archived, or
    `null` if it is not archived.

    format: date-time

  - `created_at: string`

    RFC 3339 datetime string indicating when the Tunnel was created.

    format: date-time

  - `display_name: string or null`

    Human-readable name for the Tunnel (1–255 characters), or `null` if unset or
    withheld.

  - `domain: string`

    Anthropic-assigned hostname for the Tunnel. MCP server URLs whose host is a
    subdomain of this value are routed through the Tunnel. Globally unique and
    never reused, even after the Tunnel is archived.

  - `workspace_id: string or null`

    ID of the Workspace this Tunnel belongs to. May be `null` for a Tunnel in
    the default Workspace. A Tunnel never moves to another Workspace.

### Beta Organization Tunnel Token

- `BetaOrganizationTunnelToken object`

  - `type: "tunnel_token"`

    Object type. Always `tunnel_token` for Tunnel Tokens.

    default: tunnel_token

  - `id: string`

    Stable identifier for the current token value. Changes when the token is
    rotated.

  - `tunnel_token: string`

    The tunnel's connection token.

## MCP Tunnels › Tunnel Certificates

### Create Tunnel Certificate

**POST** `/v1/organizations/tunnels/{tunnel_id}/certificates`

**Deprecated**

**Deprecated.** This Admin API endpoint is superseded by `/v1/tunnels` on the Claude API and will be removed after a migration window. New integrations should use [`/v1/tunnels`](https://platform.claude.com/docs/en/api/beta/tunnels?sdk=http) with the `anthropic-beta: mcp-tunnels-2026-06-22` header and a WIF token carrying the `workspace:manage_tunnels` scope. Existing integrations continue to work with the `mcp-tunnels-2026-05-19` header and `org:manage_tunnels` scope during the migration window.

Register a public CA certificate for the tunnel.

Anthropic verifies the gateway's server certificate against this CA
when it terminates the inner TLS session. The PEM body must contain
exactly one X.509 certificate and no private-key material. A tunnel
holds at most two non-archived certificates.

#### Path parameters

- `tunnel_id: string`

  ID of the Tunnel.

#### Headers

- `"anthropic-version": optional string`

  The version of the Claude API you want to use.

  Read more about versioning and our version history [here](https://platform.claude.com/docs/en/api/versioning?sdk=http).

- `"anthropic-beta": array of AnthropicBeta`

  This endpoint is in beta: requests must send `mcp-tunnels-2026-05-19` in this header.

  - `string`

  - `"computer-use-2024-10-22"`

  - `"computer-use-2025-01-24"`

  - `"output-128k-2025-02-19"`

  - `"mcp-client-2025-04-04"`

  - `"mcp-client-2025-11-20"`

  - `"dev-full-thinking-2025-05-14"`

  - `"interleaved-thinking-2025-05-14"`

  - `"code-execution-2025-05-22"`

  - `"context-1m-2025-08-07"`

  - `"context-management-2025-06-27"`

  - `"model-context-window-exceeded-2025-08-26"`

  - `"fast-mode-2026-02-01"`

  - `"output-300k-2026-03-24"`

  - `"user-profiles-2026-03-24"`

  - `"user-profiles-2026-08-18"`

  - `"user-profiles-2026-09-04"`

  - `"advisor-tool-2026-03-01"`

  - `"managed-agents-2026-04-01"`

  - `"dreaming-2026-04-21"`

  - `"thinking-token-count-2026-05-13"`

  - `"server-side-fallback-2026-06-01"`

  - `"server-side-fallback-2026-07-01"`

  - `"fallback-credit-2026-06-01"`

  - `"fallback-credit-2026-07-01"`

  - `"agent-memory-2026-07-22"`

  - `"mid-conversation-tool-changes-2026-07-01"`

  - `"compact-2026-01-12"`

  - `"computer-use-2025-11-24"`

  - `"mcp-tunnels-2026-06-22"`

  - `"structured-outputs-2025-11-13"`

  - `"task-budgets-2026-03-13"`

  - `"thinking-display-updates-2026-08-18"`

  - `"mid-conversation-output-config-2026-07-01"`

  - `"thinking-binding-controls-2026-08-01"`

  - `"mid-conversation-system-clear-at-2026-08-21"`

  - `"compact-2026-09-04"`

  - `"inline-tools-2026-09-15"`

  - `"mcp-client-2026-09-15"`

  - `"ce-plugins-2026-09-01"`

  - `"spend-limit-reads-2026-09-26"`

  - `"telemetry-destinations-2026-08-11"`

  - `"webhooks-2026-10-07"`

  - `"admin-user-sign-out-2026-10-08"`

  - `"message-threads-2026-08-12"`

  - `"analytics-usage-cost-2026-08-24"`

  - `"experimental-claude-tag-2026-10-21"`

  - `"admin-ip-allowlist-2026-10-22"`

  - `"ce-claude-code-managed-settings-2026-10-06"`

  - `"ce-connectors-2026-09-16"`

  - `"ce-project-tags-2026-10-09"`

  - `"efs-2026-10-01"`

  - `"google-managed-data-controls-2026-09-01"`

  - `"mcp-client-2026-11-21"`

  - `"platform-efs-attestation-2026-11-05"`

  - `"resumption-2026-10-08"`

  - `"thinking-display-titles-2026-12-01"`

  - `"user-profiles-billing-2026-10-01"`

#### Body parameters

- `ca_certificate_pem: string`

  PEM-encoded X.509 CA certificate. Must contain exactly one certificate and
  no private-key material.

  maxLength: 8192

#### Returns

- `BetaOrganizationTunnelCertificate object`

  - `type: "tunnel_certificate"`

    Object type. Always `tunnel_certificate` for Tunnel Certificates.

    default: tunnel_certificate

  - `id: string`

    ID of the Tunnel Certificate.

  - `archived_at: string or null`

    RFC 3339 datetime string indicating when the certificate was archived, or
    `null` if it is not archived.

    format: date-time

  - `created_at: string`

    RFC 3339 datetime string indicating when the certificate was registered.

    format: date-time

  - `expires_at: string or null`

    RFC 3339 datetime string indicating when the certificate expires, or
    `null` if it does not expire.

    format: date-time

  - `fingerprint: string`

    The certificate's SHA-256 fingerprint, as a lowercase hex string.

  - `tunnel_id: string`

    ID of the Tunnel this certificate is registered against.

#### Errors

Any method can also return the general [HTTP errors](https://platform.claude.com/docs/en/api/errors?sdk=http).

Each code below is the value of `error.details.error_code` in the response body.

- `sandbox_egress_restricted` (HTTP status 403)

  The request came from a Claude sandbox with restricted network access, which is not allowed to make this request. Send it from outside the sandbox, or from a sandbox with unrestricted network access.

#### Example

```bash
curl https://api.anthropic.com/v1/organizations/tunnels/$TUNNEL_ID/certificates \
    -H 'Content-Type: application/json' \
    -H 'anthropic-version: 2026-10-21' \
    -H 'anthropic-beta: mcp-tunnels-2026-05-19' \
    -H "Authorization: Bearer $ANTHROPIC_API_KEY" \
    -d '{
          "ca_certificate_pem": "-----BEGIN CERTIFICATE-----\nMIIBexampleEXAMPLEexampleEXAMPLEexampleEXAMPLEexampleEXAMPLEexa\n...illustrative placeholder, not a real certificate...\n-----END CERTIFICATE-----\n"
        }'
```

##### Response (200)

```json
{
  "id": "tcrt_01JmWq4ZxnBvR7tKpY2sLdH9",
  "archived_at": "2024-11-01T23:59:27.427722Z",
  "created_at": "2024-10-30T23:58:27.427722Z",
  "expires_at": "2024-10-30T23:58:27.427722Z",
  "fingerprint": "9f86d081884c7d659a2feaa0c55ad015a3bf4f1b2b0b822cd15d6c15b0f00a08",
  "tunnel_id": "tnl_01Hx9Kp2RtQvMn3sWbYdLcF8",
  "type": "tunnel_certificate"
}
```

### List Tunnel Certificates

**GET** `/v1/organizations/tunnels/{tunnel_id}/certificates`

**Deprecated**

**Deprecated.** This Admin API endpoint is superseded by `/v1/tunnels` on the Claude API and will be removed after a migration window. New integrations should use [`/v1/tunnels`](https://platform.claude.com/docs/en/api/beta/tunnels?sdk=http) with the `anthropic-beta: mcp-tunnels-2026-06-22` header and a WIF token carrying the `workspace:manage_tunnels` scope. Existing integrations continue to work with the `mcp-tunnels-2026-05-19` header and `org:manage_tunnels` scope during the migration window.

List the certificates registered on a tunnel.

Archived certificates are excluded unless `include_archived` is set.

#### Path parameters

- `tunnel_id: string`

  ID of the Tunnel.

#### Query parameters

- `include_archived: optional boolean`

  Include archived certificates in the results. Archived certificates are
  excluded by default.

  default: false

- `limit: optional number`

  Maximum number of certificates to return.

  default: 20, minimum: 1, maximum: 1000

- `page: optional string`

  A tunnel has at most two active certificates, so this list is not
  paginated.

#### Headers

- `"anthropic-version": optional string`

  The version of the Claude API you want to use.

  Read more about versioning and our version history [here](https://platform.claude.com/docs/en/api/versioning?sdk=http).

- `"anthropic-beta": array of AnthropicBeta`

  This endpoint is in beta: requests must send `mcp-tunnels-2026-05-19` in this header.

  - `string`

  - `"computer-use-2024-10-22"`

  - `"computer-use-2025-01-24"`

  - `"output-128k-2025-02-19"`

  - `"mcp-client-2025-04-04"`

  - `"mcp-client-2025-11-20"`

  - `"dev-full-thinking-2025-05-14"`

  - `"interleaved-thinking-2025-05-14"`

  - `"code-execution-2025-05-22"`

  - `"context-1m-2025-08-07"`

  - `"context-management-2025-06-27"`

  - `"model-context-window-exceeded-2025-08-26"`

  - `"fast-mode-2026-02-01"`

  - `"output-300k-2026-03-24"`

  - `"user-profiles-2026-03-24"`

  - `"user-profiles-2026-08-18"`

  - `"user-profiles-2026-09-04"`

  - `"advisor-tool-2026-03-01"`

  - `"managed-agents-2026-04-01"`

  - `"dreaming-2026-04-21"`

  - `"thinking-token-count-2026-05-13"`

  - `"server-side-fallback-2026-06-01"`

  - `"server-side-fallback-2026-07-01"`

  - `"fallback-credit-2026-06-01"`

  - `"fallback-credit-2026-07-01"`

  - `"agent-memory-2026-07-22"`

  - `"mid-conversation-tool-changes-2026-07-01"`

  - `"compact-2026-01-12"`

  - `"computer-use-2025-11-24"`

  - `"mcp-tunnels-2026-06-22"`

  - `"structured-outputs-2025-11-13"`

  - `"task-budgets-2026-03-13"`

  - `"thinking-display-updates-2026-08-18"`

  - `"mid-conversation-output-config-2026-07-01"`

  - `"thinking-binding-controls-2026-08-01"`

  - `"mid-conversation-system-clear-at-2026-08-21"`

  - `"compact-2026-09-04"`

  - `"inline-tools-2026-09-15"`

  - `"mcp-client-2026-09-15"`

  - `"ce-plugins-2026-09-01"`

  - `"spend-limit-reads-2026-09-26"`

  - `"telemetry-destinations-2026-08-11"`

  - `"webhooks-2026-10-07"`

  - `"admin-user-sign-out-2026-10-08"`

  - `"message-threads-2026-08-12"`

  - `"analytics-usage-cost-2026-08-24"`

  - `"experimental-claude-tag-2026-10-21"`

  - `"admin-ip-allowlist-2026-10-22"`

  - `"ce-claude-code-managed-settings-2026-10-06"`

  - `"ce-connectors-2026-09-16"`

  - `"ce-project-tags-2026-10-09"`

  - `"efs-2026-10-01"`

  - `"google-managed-data-controls-2026-09-01"`

  - `"mcp-client-2026-11-21"`

  - `"platform-efs-attestation-2026-11-05"`

  - `"resumption-2026-10-08"`

  - `"thinking-display-titles-2026-12-01"`

  - `"user-profiles-billing-2026-10-01"`

#### Returns

- `data: array of BetaOrganizationTunnelCertificate`

  - `type: "tunnel_certificate"`

    Object type. Always `tunnel_certificate` for Tunnel Certificates.

    default: tunnel_certificate

  - `id: string`

    ID of the Tunnel Certificate.

  - `archived_at: string or null`

    RFC 3339 datetime string indicating when the certificate was archived, or
    `null` if it is not archived.

    format: date-time

  - `created_at: string`

    RFC 3339 datetime string indicating when the certificate was registered.

    format: date-time

  - `expires_at: string or null`

    RFC 3339 datetime string indicating when the certificate expires, or
    `null` if it does not expire.

    format: date-time

  - `fingerprint: string`

    The certificate's SHA-256 fingerprint, as a lowercase hex string.

  - `tunnel_id: string`

    ID of the Tunnel this certificate is registered against.

- `next_page: string or null`

  Opaque cursor for the next page, or `null` if there are no more results.

#### Errors

Any method can also return the general [HTTP errors](https://platform.claude.com/docs/en/api/errors?sdk=http).

Each code below is the value of `error.details.error_code` in the response body.

- `sandbox_egress_restricted` (HTTP status 403)

  The request came from a Claude sandbox with restricted network access, which is not allowed to make this request. Send it from outside the sandbox, or from a sandbox with unrestricted network access.

#### Example

```bash
curl https://api.anthropic.com/v1/organizations/tunnels/$TUNNEL_ID/certificates \
    -H 'anthropic-version: 2026-10-21' \
    -H 'anthropic-beta: mcp-tunnels-2026-05-19' \
    -H "Authorization: Bearer $ANTHROPIC_API_KEY"
```

##### Response (200)

```json
{
  "data": [
    {
      "id": "tcrt_01JmWq4ZxnBvR7tKpY2sLdH9",
      "archived_at": "2024-11-01T23:59:27.427722Z",
      "created_at": "2024-10-30T23:58:27.427722Z",
      "expires_at": "2024-10-30T23:58:27.427722Z",
      "fingerprint": "9f86d081884c7d659a2feaa0c55ad015a3bf4f1b2b0b822cd15d6c15b0f00a08",
      "tunnel_id": "tnl_01Hx9Kp2RtQvMn3sWbYdLcF8",
      "type": "tunnel_certificate"
    }
  ],
  "next_page": "page_MjAyNS0wNS0xNFQwMDowMDowMFo="
}
```

### Get Tunnel Certificate

**GET** `/v1/organizations/tunnels/{tunnel_id}/certificates/{certificate_id}`

**Deprecated**

**Deprecated.** This Admin API endpoint is superseded by `/v1/tunnels` on the Claude API and will be removed after a migration window. New integrations should use [`/v1/tunnels`](https://platform.claude.com/docs/en/api/beta/tunnels?sdk=http) with the `anthropic-beta: mcp-tunnels-2026-06-22` header and a WIF token carrying the `workspace:manage_tunnels` scope. Existing integrations continue to work with the `mcp-tunnels-2026-05-19` header and `org:manage_tunnels` scope during the migration window.

Retrieve a single certificate registered on a tunnel by ID.

#### Path parameters

- `tunnel_id: string`

  ID of the Tunnel.

- `certificate_id: string`

  ID of the Tunnel Certificate.

#### Headers

- `"anthropic-version": optional string`

  The version of the Claude API you want to use.

  Read more about versioning and our version history [here](https://platform.claude.com/docs/en/api/versioning?sdk=http).

- `"anthropic-beta": array of AnthropicBeta`

  This endpoint is in beta: requests must send `mcp-tunnels-2026-05-19` in this header.

  - `string`

  - `"computer-use-2024-10-22"`

  - `"computer-use-2025-01-24"`

  - `"output-128k-2025-02-19"`

  - `"mcp-client-2025-04-04"`

  - `"mcp-client-2025-11-20"`

  - `"dev-full-thinking-2025-05-14"`

  - `"interleaved-thinking-2025-05-14"`

  - `"code-execution-2025-05-22"`

  - `"context-1m-2025-08-07"`

  - `"context-management-2025-06-27"`

  - `"model-context-window-exceeded-2025-08-26"`

  - `"fast-mode-2026-02-01"`

  - `"output-300k-2026-03-24"`

  - `"user-profiles-2026-03-24"`

  - `"user-profiles-2026-08-18"`

  - `"user-profiles-2026-09-04"`

  - `"advisor-tool-2026-03-01"`

  - `"managed-agents-2026-04-01"`

  - `"dreaming-2026-04-21"`

  - `"thinking-token-count-2026-05-13"`

  - `"server-side-fallback-2026-06-01"`

  - `"server-side-fallback-2026-07-01"`

  - `"fallback-credit-2026-06-01"`

  - `"fallback-credit-2026-07-01"`

  - `"agent-memory-2026-07-22"`

  - `"mid-conversation-tool-changes-2026-07-01"`

  - `"compact-2026-01-12"`

  - `"computer-use-2025-11-24"`

  - `"mcp-tunnels-2026-06-22"`

  - `"structured-outputs-2025-11-13"`

  - `"task-budgets-2026-03-13"`

  - `"thinking-display-updates-2026-08-18"`

  - `"mid-conversation-output-config-2026-07-01"`

  - `"thinking-binding-controls-2026-08-01"`

  - `"mid-conversation-system-clear-at-2026-08-21"`

  - `"compact-2026-09-04"`

  - `"inline-tools-2026-09-15"`

  - `"mcp-client-2026-09-15"`

  - `"ce-plugins-2026-09-01"`

  - `"spend-limit-reads-2026-09-26"`

  - `"telemetry-destinations-2026-08-11"`

  - `"webhooks-2026-10-07"`

  - `"admin-user-sign-out-2026-10-08"`

  - `"message-threads-2026-08-12"`

  - `"analytics-usage-cost-2026-08-24"`

  - `"experimental-claude-tag-2026-10-21"`

  - `"admin-ip-allowlist-2026-10-22"`

  - `"ce-claude-code-managed-settings-2026-10-06"`

  - `"ce-connectors-2026-09-16"`

  - `"ce-project-tags-2026-10-09"`

  - `"efs-2026-10-01"`

  - `"google-managed-data-controls-2026-09-01"`

  - `"mcp-client-2026-11-21"`

  - `"platform-efs-attestation-2026-11-05"`

  - `"resumption-2026-10-08"`

  - `"thinking-display-titles-2026-12-01"`

  - `"user-profiles-billing-2026-10-01"`

#### Returns

- `BetaOrganizationTunnelCertificate object`

  - `type: "tunnel_certificate"`

    Object type. Always `tunnel_certificate` for Tunnel Certificates.

    default: tunnel_certificate

  - `id: string`

    ID of the Tunnel Certificate.

  - `archived_at: string or null`

    RFC 3339 datetime string indicating when the certificate was archived, or
    `null` if it is not archived.

    format: date-time

  - `created_at: string`

    RFC 3339 datetime string indicating when the certificate was registered.

    format: date-time

  - `expires_at: string or null`

    RFC 3339 datetime string indicating when the certificate expires, or
    `null` if it does not expire.

    format: date-time

  - `fingerprint: string`

    The certificate's SHA-256 fingerprint, as a lowercase hex string.

  - `tunnel_id: string`

    ID of the Tunnel this certificate is registered against.

#### Errors

Any method can also return the general [HTTP errors](https://platform.claude.com/docs/en/api/errors?sdk=http).

Each code below is the value of `error.details.error_code` in the response body.

- `sandbox_egress_restricted` (HTTP status 403)

  The request came from a Claude sandbox with restricted network access, which is not allowed to make this request. Send it from outside the sandbox, or from a sandbox with unrestricted network access.

#### Example

```bash
curl https://api.anthropic.com/v1/organizations/tunnels/$TUNNEL_ID/certificates/$CERTIFICATE_ID \
    -H 'anthropic-version: 2026-10-21' \
    -H 'anthropic-beta: mcp-tunnels-2026-05-19' \
    -H "Authorization: Bearer $ANTHROPIC_API_KEY"
```

##### Response (200)

```json
{
  "id": "tcrt_01JmWq4ZxnBvR7tKpY2sLdH9",
  "archived_at": "2024-11-01T23:59:27.427722Z",
  "created_at": "2024-10-30T23:58:27.427722Z",
  "expires_at": "2024-10-30T23:58:27.427722Z",
  "fingerprint": "9f86d081884c7d659a2feaa0c55ad015a3bf4f1b2b0b822cd15d6c15b0f00a08",
  "tunnel_id": "tnl_01Hx9Kp2RtQvMn3sWbYdLcF8",
  "type": "tunnel_certificate"
}
```

### Archive Tunnel Certificate

**POST** `/v1/organizations/tunnels/{tunnel_id}/certificates/{certificate_id}/archive`

**Deprecated**

**Deprecated.** This Admin API endpoint is superseded by `/v1/tunnels` on the Claude API and will be removed after a migration window. New integrations should use [`/v1/tunnels`](https://platform.claude.com/docs/en/api/beta/tunnels?sdk=http) with the `anthropic-beta: mcp-tunnels-2026-06-22` header and a WIF token carrying the `workspace:manage_tunnels` scope. Existing integrations continue to work with the `mcp-tunnels-2026-05-19` header and `org:manage_tunnels` scope during the migration window.

Archive a certificate, removing it from the set Anthropic trusts for this tunnel.

The certificate record is retained. Archiving the last non-archived
certificate is permitted; the tunnel rejects MCP traffic until a new
certificate is added.

#### Path parameters

- `tunnel_id: string`

  ID of the Tunnel.

- `certificate_id: string`

  ID of the Tunnel Certificate.

#### Headers

- `"anthropic-version": optional string`

  The version of the Claude API you want to use.

  Read more about versioning and our version history [here](https://platform.claude.com/docs/en/api/versioning?sdk=http).

- `"anthropic-beta": array of AnthropicBeta`

  This endpoint is in beta: requests must send `mcp-tunnels-2026-05-19` in this header.

  - `string`

  - `"computer-use-2024-10-22"`

  - `"computer-use-2025-01-24"`

  - `"output-128k-2025-02-19"`

  - `"mcp-client-2025-04-04"`

  - `"mcp-client-2025-11-20"`

  - `"dev-full-thinking-2025-05-14"`

  - `"interleaved-thinking-2025-05-14"`

  - `"code-execution-2025-05-22"`

  - `"context-1m-2025-08-07"`

  - `"context-management-2025-06-27"`

  - `"model-context-window-exceeded-2025-08-26"`

  - `"fast-mode-2026-02-01"`

  - `"output-300k-2026-03-24"`

  - `"user-profiles-2026-03-24"`

  - `"user-profiles-2026-08-18"`

  - `"user-profiles-2026-09-04"`

  - `"advisor-tool-2026-03-01"`

  - `"managed-agents-2026-04-01"`

  - `"dreaming-2026-04-21"`

  - `"thinking-token-count-2026-05-13"`

  - `"server-side-fallback-2026-06-01"`

  - `"server-side-fallback-2026-07-01"`

  - `"fallback-credit-2026-06-01"`

  - `"fallback-credit-2026-07-01"`

  - `"agent-memory-2026-07-22"`

  - `"mid-conversation-tool-changes-2026-07-01"`

  - `"compact-2026-01-12"`

  - `"computer-use-2025-11-24"`

  - `"mcp-tunnels-2026-06-22"`

  - `"structured-outputs-2025-11-13"`

  - `"task-budgets-2026-03-13"`

  - `"thinking-display-updates-2026-08-18"`

  - `"mid-conversation-output-config-2026-07-01"`

  - `"thinking-binding-controls-2026-08-01"`

  - `"mid-conversation-system-clear-at-2026-08-21"`

  - `"compact-2026-09-04"`

  - `"inline-tools-2026-09-15"`

  - `"mcp-client-2026-09-15"`

  - `"ce-plugins-2026-09-01"`

  - `"spend-limit-reads-2026-09-26"`

  - `"telemetry-destinations-2026-08-11"`

  - `"webhooks-2026-10-07"`

  - `"admin-user-sign-out-2026-10-08"`

  - `"message-threads-2026-08-12"`

  - `"analytics-usage-cost-2026-08-24"`

  - `"experimental-claude-tag-2026-10-21"`

  - `"admin-ip-allowlist-2026-10-22"`

  - `"ce-claude-code-managed-settings-2026-10-06"`

  - `"ce-connectors-2026-09-16"`

  - `"ce-project-tags-2026-10-09"`

  - `"efs-2026-10-01"`

  - `"google-managed-data-controls-2026-09-01"`

  - `"mcp-client-2026-11-21"`

  - `"platform-efs-attestation-2026-11-05"`

  - `"resumption-2026-10-08"`

  - `"thinking-display-titles-2026-12-01"`

  - `"user-profiles-billing-2026-10-01"`

#### Returns

- `BetaOrganizationTunnelCertificate object`

  - `type: "tunnel_certificate"`

    Object type. Always `tunnel_certificate` for Tunnel Certificates.

    default: tunnel_certificate

  - `id: string`

    ID of the Tunnel Certificate.

  - `archived_at: string or null`

    RFC 3339 datetime string indicating when the certificate was archived, or
    `null` if it is not archived.

    format: date-time

  - `created_at: string`

    RFC 3339 datetime string indicating when the certificate was registered.

    format: date-time

  - `expires_at: string or null`

    RFC 3339 datetime string indicating when the certificate expires, or
    `null` if it does not expire.

    format: date-time

  - `fingerprint: string`

    The certificate's SHA-256 fingerprint, as a lowercase hex string.

  - `tunnel_id: string`

    ID of the Tunnel this certificate is registered against.

#### Errors

Any method can also return the general [HTTP errors](https://platform.claude.com/docs/en/api/errors?sdk=http).

Each code below is the value of `error.details.error_code` in the response body.

- `sandbox_egress_restricted` (HTTP status 403)

  The request came from a Claude sandbox with restricted network access, which is not allowed to make this request. Send it from outside the sandbox, or from a sandbox with unrestricted network access.

#### Example

```bash
curl https://api.anthropic.com/v1/organizations/tunnels/$TUNNEL_ID/certificates/$CERTIFICATE_ID/archive \
    -X POST \
    -H 'Content-Length: 0' \
    -H 'anthropic-version: 2026-10-21' \
    -H 'anthropic-beta: mcp-tunnels-2026-05-19' \
    -H "Authorization: Bearer $ANTHROPIC_API_KEY"
```

##### Response (200)

```json
{
  "id": "tcrt_01JmWq4ZxnBvR7tKpY2sLdH9",
  "archived_at": "2024-11-01T23:59:27.427722Z",
  "created_at": "2024-10-30T23:58:27.427722Z",
  "expires_at": "2024-10-30T23:58:27.427722Z",
  "fingerprint": "9f86d081884c7d659a2feaa0c55ad015a3bf4f1b2b0b822cd15d6c15b0f00a08",
  "tunnel_id": "tnl_01Hx9Kp2RtQvMn3sWbYdLcF8",
  "type": "tunnel_certificate"
}
```