---
title: Members
url: https://platform.claude.com/docs/en/api/beta/organization/workspaces/members
---

# Members

## List Workspace Members

**GET** `/v1/organizations/workspaces/{workspace_id}/members`

List Workspace Members

### Path parameters

- `workspace_id: string`

  ID of the Workspace.

### Query parameters

- `after_id: optional string`

  ID of the object to use as a cursor for pagination. When provided, returns the page of results immediately after this object.

- `before_id: optional string`

  ID of the object to use as a cursor for pagination. When provided, returns the page of results immediately before this object.

- `limit: optional number`

  Number of items to return per page.

  Defaults to `20`. Ranges from `1` to `1000`.

  default: 20, minimum: 1, maximum: 1000

### Headers

- `"anthropic-version": optional string`

  The version of the Claude API you want to use.

  Read more about versioning and our version history [here](https://platform.claude.com/docs/en/api/versioning?sdk=http).

### Returns

- `data: array of BetaWorkspaceMember`

  - `type: "workspace_member"`

    Object type.

    For Workspace Members, this is always `"workspace_member"`.

    default: workspace_member

  - `user_id: string`

    ID of the User.

  - `workspace_id: string`

    ID of the Workspace.

  - `workspace_role: BetaWorkspaceRole`

    Role of the Workspace Member.

    - `"workspace_admin"`

    - `"workspace_billing"`

    - `"workspace_developer"`

    - `"workspace_restricted_developer"`

    - `"workspace_user"`

- `first_id: string or null`

  First ID in the `data` list. Can be used as the `before_id` for the previous page.

- `has_more: boolean`

  Indicates if there are more results in the requested page direction.

- `last_id: string or null`

  Last ID in the `data` list. Can be used as the `after_id` for the next page.

### Example

```bash
curl https://api.anthropic.com/v1/organizations/workspaces/$WORKSPACE_ID/members \
    -H 'anthropic-version: 2026-10-21' \
    -H "Authorization: Bearer $ANTHROPIC_API_KEY"
```

#### Response (200)

```json
{
  "data": [
    {
      "type": "workspace_member",
      "user_id": "user_01WxYzAbCdEfGhJkMnPqRsTu",
      "workspace_id": "wrkspc_01AbCdEfGhJkLmNpQrStUvWx",
      "workspace_role": "workspace_admin"
    }
  ],
  "first_id": "first_id",
  "has_more": true,
  "last_id": "last_id"
}
```

## Create Workspace Member

**POST** `/v1/organizations/workspaces/{workspace_id}/members`

Create Workspace Member

### Path parameters

- `workspace_id: string`

  ID of the Workspace.

### Headers

- `"anthropic-version": optional string`

  The version of the Claude API you want to use.

  Read more about versioning and our version history [here](https://platform.claude.com/docs/en/api/versioning?sdk=http).

### Body parameters

- `user_id: string`

  ID of the User.

- `workspace_role: BetaNoBillingWorkspaceRole`

  Role of the new Workspace Member. Cannot be `workspace_billing`.

  - `"workspace_admin"`

  - `"workspace_developer"`

  - `"workspace_restricted_developer"`

  - `"workspace_user"`

### Returns

- `BetaWorkspaceMember object`

  - `type: "workspace_member"`

    Object type.

    For Workspace Members, this is always `"workspace_member"`.

    default: workspace_member

  - `user_id: string`

    ID of the User.

  - `workspace_id: string`

    ID of the Workspace.

  - `workspace_role: BetaWorkspaceRole`

    Role of the Workspace Member.

    - `"workspace_admin"`

    - `"workspace_billing"`

    - `"workspace_developer"`

    - `"workspace_restricted_developer"`

    - `"workspace_user"`

### Errors

Any method can also return the general [HTTP errors](https://platform.claude.com/docs/en/api/errors?sdk=http).

Each code below is the value of `error.details.error_code` in the response body.

- `workspace_member_limit_exceeded` (HTTP status 400)

  The workspace has reached the member limit that Anthropic set for it.

- `sandbox_egress_restricted` (HTTP status 403)

  The request came from a Claude sandbox with restricted network access, which is not allowed to make this request. Send it from outside the sandbox, or from a sandbox with unrestricted network access.

### Example

```bash
curl https://api.anthropic.com/v1/organizations/workspaces/$WORKSPACE_ID/members \
    -H 'Content-Type: application/json' \
    -H 'anthropic-version: 2026-10-21' \
    -H "Authorization: Bearer $ANTHROPIC_API_KEY" \
    -d '{
          "user_id": "user_01WxYzAbCdEfGhJkMnPqRsTu",
          "workspace_role": "workspace_admin"
        }'
```

#### Response (200)

```json
{
  "type": "workspace_member",
  "user_id": "user_01WxYzAbCdEfGhJkMnPqRsTu",
  "workspace_id": "wrkspc_01AbCdEfGhJkLmNpQrStUvWx",
  "workspace_role": "workspace_admin"
}
```

## Get Workspace Member

**GET** `/v1/organizations/workspaces/{workspace_id}/members/{user_id}`

Get Workspace Member

### Path parameters

- `workspace_id: string`

  ID of the Workspace.

- `user_id: string`

  ID of the User.

### Headers

- `"anthropic-version": optional string`

  The version of the Claude API you want to use.

  Read more about versioning and our version history [here](https://platform.claude.com/docs/en/api/versioning?sdk=http).

### Returns

- `BetaWorkspaceMember object`

  - `type: "workspace_member"`

    Object type.

    For Workspace Members, this is always `"workspace_member"`.

    default: workspace_member

  - `user_id: string`

    ID of the User.

  - `workspace_id: string`

    ID of the Workspace.

  - `workspace_role: BetaWorkspaceRole`

    Role of the Workspace Member.

    - `"workspace_admin"`

    - `"workspace_billing"`

    - `"workspace_developer"`

    - `"workspace_restricted_developer"`

    - `"workspace_user"`

### Example

```bash
curl https://api.anthropic.com/v1/organizations/workspaces/$WORKSPACE_ID/members/$USER_ID \
    -H 'anthropic-version: 2026-10-21' \
    -H "Authorization: Bearer $ANTHROPIC_API_KEY"
```

#### Response (200)

```json
{
  "type": "workspace_member",
  "user_id": "user_01WxYzAbCdEfGhJkMnPqRsTu",
  "workspace_id": "wrkspc_01AbCdEfGhJkLmNpQrStUvWx",
  "workspace_role": "workspace_admin"
}
```

## Update Workspace Member

**POST** `/v1/organizations/workspaces/{workspace_id}/members/{user_id}`

Update Workspace Member

### Path parameters

- `workspace_id: string`

  ID of the Workspace.

- `user_id: string`

  ID of the User.

### Headers

- `"anthropic-version": optional string`

  The version of the Claude API you want to use.

  Read more about versioning and our version history [here](https://platform.claude.com/docs/en/api/versioning?sdk=http).

### Body parameters

- `workspace_role: BetaWorkspaceRole`

  New workspace role for the User.

  - `"workspace_admin"`

  - `"workspace_billing"`

  - `"workspace_developer"`

  - `"workspace_restricted_developer"`

  - `"workspace_user"`

### Returns

- `BetaWorkspaceMember object`

  - `type: "workspace_member"`

    Object type.

    For Workspace Members, this is always `"workspace_member"`.

    default: workspace_member

  - `user_id: string`

    ID of the User.

  - `workspace_id: string`

    ID of the Workspace.

  - `workspace_role: BetaWorkspaceRole`

    Role of the Workspace Member.

    - `"workspace_admin"`

    - `"workspace_billing"`

    - `"workspace_developer"`

    - `"workspace_restricted_developer"`

    - `"workspace_user"`

### Errors

Any method can also return the general [HTTP errors](https://platform.claude.com/docs/en/api/errors?sdk=http).

Each code below is the value of `error.details.error_code` in the response body.

- `workspace_member_limit_exceeded` (HTTP status 400)

  The workspace has reached the member limit that Anthropic set for it.

- `sandbox_egress_restricted` (HTTP status 403)

  The request came from a Claude sandbox with restricted network access, which is not allowed to make this request. Send it from outside the sandbox, or from a sandbox with unrestricted network access.

### Example

```bash
curl https://api.anthropic.com/v1/organizations/workspaces/$WORKSPACE_ID/members/$USER_ID \
    -H 'Content-Type: application/json' \
    -H 'anthropic-version: 2026-10-21' \
    -H "Authorization: Bearer $ANTHROPIC_API_KEY" \
    -d '{
          "workspace_role": "workspace_admin"
        }'
```

#### Response (200)

```json
{
  "type": "workspace_member",
  "user_id": "user_01WxYzAbCdEfGhJkMnPqRsTu",
  "workspace_id": "wrkspc_01AbCdEfGhJkLmNpQrStUvWx",
  "workspace_role": "workspace_admin"
}
```

## Delete Workspace Member

**DELETE** `/v1/organizations/workspaces/{workspace_id}/members/{user_id}`

Delete Workspace Member

### Path parameters

- `workspace_id: string`

  ID of the Workspace.

- `user_id: string`

  ID of the User.

### Headers

- `"anthropic-version": optional string`

  The version of the Claude API you want to use.

  Read more about versioning and our version history [here](https://platform.claude.com/docs/en/api/versioning?sdk=http).

### Returns

- `type: "workspace_member_deleted"`

  Deleted object type.

  For Workspace Members, this is always `"workspace_member_deleted"`.

  default: workspace_member_deleted

- `user_id: string`

  ID of the User.

- `workspace_id: string`

  ID of the Workspace.

### Errors

Any method can also return the general [HTTP errors](https://platform.claude.com/docs/en/api/errors?sdk=http).

Each code below is the value of `error.details.error_code` in the response body.

- `sandbox_egress_restricted` (HTTP status 403)

  The request came from a Claude sandbox with restricted network access, which is not allowed to make this request. Send it from outside the sandbox, or from a sandbox with unrestricted network access.

### Example

```bash
curl https://api.anthropic.com/v1/organizations/workspaces/$WORKSPACE_ID/members/$USER_ID \
    -X DELETE \
    -H 'anthropic-version: 2026-10-21' \
    -H "Authorization: Bearer $ANTHROPIC_API_KEY"
```

#### Response (200)

```json
{
  "type": "workspace_member_deleted",
  "user_id": "user_01WxYzAbCdEfGhJkMnPqRsTu",
  "workspace_id": "wrkspc_01AbCdEfGhJkLmNpQrStUvWx"
}
```

## Domain types

### Member Remove Response

- `MemberRemoveResponse object`

  - `type: "workspace_member_deleted"`

    Deleted object type.

    For Workspace Members, this is always `"workspace_member_deleted"`.

    default: workspace_member_deleted

  - `user_id: string`

    ID of the User.

  - `workspace_id: string`

    ID of the Workspace.