---
title: Members
url: https://platform.claude.com/docs/en/api/beta/organization/rbac_groups/members
---

# Members

## List RBAC Group Members

**GET** `/v1/organizations/rbac_groups/{rbac_group_id}/members`

List members of an RBAC Group.

The RBAC Groups API is available to Claude Enterprise organizations only.

### Path parameters

- `rbac_group_id: string`

  ID of the RBAC Group.

### Query parameters

- `limit: optional number`

  Number of items to return per page.

  Defaults to `20`. Ranges from `1` to `1000`.

  default: 20, minimum: 1, maximum: 1000

- `page: optional string`

  Optionally set to the `next_page` token from the previous response.

### Headers

- `"anthropic-version": optional string`

  The version of the Claude API you want to use.

  Read more about versioning and our version history [here](https://platform.claude.com/docs/en/api/versioning?sdk=http).

### Returns

- `data: array of BetaRBACGroupMember`

  - `type: "rbac_group_member"`

    Object type.

    For RBAC Group Members, this is always `"rbac_group_member"`.

    default: rbac_group_member

  - `created_at: string`

    RFC 3339 timestamp of when the User was added to the RBAC Group.

    format: date-time

  - `email: string`

    Email of the User.

  - `rbac_group_id: string`

    ID of the RBAC Group.

  - `user_id: string`

    ID of the User.

- `has_more: boolean`

  Indicates if there are more results in the requested page direction.

- `next_page: string or null`

  Token to provide in as `page` in the subsequent request to retrieve the next page of data.

### Example

```bash
curl https://api.anthropic.com/v1/organizations/rbac_groups/$RBAC_GROUP_ID/members \
    -H 'anthropic-version: 2026-10-21' \
    -H "Authorization: Bearer $ANTHROPIC_API_KEY"
```

#### Response (200)

```json
{
  "data": [
    {
      "created_at": "2024-10-30T23:58:27.427722Z",
      "email": "user@example.com",
      "rbac_group_id": "rbac_group_012rppKaSVsmTo6NqRDXQXNF",
      "type": "rbac_group_member",
      "user_id": "user_01WxYzAbCdEfGhJkMnPqRsTu"
    }
  ],
  "has_more": false,
  "next_page": "eyJjdXJzb3IiOiAicmJhY19ncm91cF8wMSJ9"
}
```

## Add RBAC Group Member

**POST** `/v1/organizations/rbac_groups/{rbac_group_id}/members`

Add a User to an RBAC Group. Membership of groups provisioned by an identity provider (source type `"scim"`) cannot be modified via the API.

The RBAC Groups API is available to Claude Enterprise organizations only.

### Path parameters

- `rbac_group_id: string`

  ID of the RBAC Group.

### Headers

- `"anthropic-version": optional string`

  The version of the Claude API you want to use.

  Read more about versioning and our version history [here](https://platform.claude.com/docs/en/api/versioning?sdk=http).

### Body parameters

- `user_id: string`

  ID of the User.

### Returns

- `BetaRBACGroupMember object`

  - `type: "rbac_group_member"`

    Object type.

    For RBAC Group Members, this is always `"rbac_group_member"`.

    default: rbac_group_member

  - `created_at: string`

    RFC 3339 timestamp of when the User was added to the RBAC Group.

    format: date-time

  - `email: string`

    Email of the User.

  - `rbac_group_id: string`

    ID of the RBAC Group.

  - `user_id: string`

    ID of the User.

### Errors

Any method can also return the general [HTTP errors](https://platform.claude.com/docs/en/api/errors?sdk=http).

Each code below is the value of `error.details.error_code` in the response body.

- `rbac_group_grants_owner_access` (HTTP status 400)

  A role attached to an RBAC Group in the request grants owner access, so this API does not add members to that group (directly or through an invite), remove its members, or delete it. Make the change in the organization's admin settings in Claude.

- `rbac_group_owner_access_unconfirmed` (HTTP status 400)

  The API could not finish checking whether an RBAC Group in the request grants owner access, so it made no change. Retrying the same request will not help. Make the change in the organization's admin settings in Claude.

- `sandbox_egress_restricted` (HTTP status 403)

  The request came from a Claude sandbox with restricted network access, which is not allowed to make this request. Send it from outside the sandbox, or from a sandbox with unrestricted network access.

### Example

```bash
curl https://api.anthropic.com/v1/organizations/rbac_groups/$RBAC_GROUP_ID/members \
    -H 'Content-Type: application/json' \
    -H 'anthropic-version: 2026-10-21' \
    -H "Authorization: Bearer $ANTHROPIC_API_KEY" \
    -d '{
          "user_id": "user_01WxYzAbCdEfGhJkMnPqRsTu"
        }'
```

#### Response (200)

```json
{
  "created_at": "2024-10-30T23:58:27.427722Z",
  "email": "user@example.com",
  "rbac_group_id": "rbac_group_012rppKaSVsmTo6NqRDXQXNF",
  "type": "rbac_group_member",
  "user_id": "user_01WxYzAbCdEfGhJkMnPqRsTu"
}
```

## Remove RBAC Group Member

**DELETE** `/v1/organizations/rbac_groups/{rbac_group_id}/members/{user_id}`

Remove a User from an RBAC Group. Membership of groups provisioned by an identity provider (source type `"scim"`) cannot be modified via the API.

The RBAC Groups API is available to Claude Enterprise organizations only.

### Path parameters

- `rbac_group_id: string`

  ID of the RBAC Group.

- `user_id: string`

  ID of the User.

### Headers

- `"anthropic-version": optional string`

  The version of the Claude API you want to use.

  Read more about versioning and our version history [here](https://platform.claude.com/docs/en/api/versioning?sdk=http).

### Returns

- `BetaDeletedRBACGroupMember object`

  - `type: "rbac_group_member_deleted"`

    Deleted object type. For RBAC Group Members, this is always `"rbac_group_member_deleted"`.

    default: rbac_group_member_deleted

  - `rbac_group_id: string`

    ID of the RBAC Group.

  - `user_id: string`

    ID of the User.

### Errors

Any method can also return the general [HTTP errors](https://platform.claude.com/docs/en/api/errors?sdk=http).

Each code below is the value of `error.details.error_code` in the response body.

- `rbac_group_grants_owner_access` (HTTP status 400)

  A role attached to an RBAC Group in the request grants owner access, so this API does not add members to that group (directly or through an invite), remove its members, or delete it. Make the change in the organization's admin settings in Claude.

- `rbac_group_owner_access_unconfirmed` (HTTP status 400)

  The API could not finish checking whether an RBAC Group in the request grants owner access, so it made no change. Retrying the same request will not help. Make the change in the organization's admin settings in Claude.

- `sandbox_egress_restricted` (HTTP status 403)

  The request came from a Claude sandbox with restricted network access, which is not allowed to make this request. Send it from outside the sandbox, or from a sandbox with unrestricted network access.

### Example

```bash
curl https://api.anthropic.com/v1/organizations/rbac_groups/$RBAC_GROUP_ID/members/$USER_ID \
    -X DELETE \
    -H 'anthropic-version: 2026-10-21' \
    -H "Authorization: Bearer $ANTHROPIC_API_KEY"
```

#### Response (200)

```json
{
  "rbac_group_id": "rbac_group_012rppKaSVsmTo6NqRDXQXNF",
  "type": "rbac_group_member_deleted",
  "user_id": "user_01WxYzAbCdEfGhJkMnPqRsTu"
}
```

## Domain types

### Beta Deleted RBAC Group Member

- `BetaDeletedRBACGroupMember object`

  - `type: "rbac_group_member_deleted"`

    Deleted object type. For RBAC Group Members, this is always `"rbac_group_member_deleted"`.

    default: rbac_group_member_deleted

  - `rbac_group_id: string`

    ID of the RBAC Group.

  - `user_id: string`

    ID of the User.

### Beta RBAC Group Member

- `BetaRBACGroupMember object`

  - `type: "rbac_group_member"`

    Object type.

    For RBAC Group Members, this is always `"rbac_group_member"`.

    default: rbac_group_member

  - `created_at: string`

    RFC 3339 timestamp of when the User was added to the RBAC Group.

    format: date-time

  - `email: string`

    Email of the User.

  - `rbac_group_id: string`

    ID of the RBAC Group.

  - `user_id: string`

    ID of the User.