---
title: Memories (Amazon Bedrock)
url: https://platform.claude.com/docs/en/api/beta/bedrock/memory_stores/memories
---

# Memories (Amazon Bedrock)

## Create a Memory

**POST** `/anthropic/v1/memory_stores/{memory_store_id}/memories`

Create a Memory

### Path parameters

- `memory_store_id: string`

  The ID of the memory store to create the memory in (`memstore_...`).

### Query parameters

- `view: optional BetaManagedAgentsMemoryView`

  Whether a `memory` or `memory_version` in the response includes its `content`. Defaults to `full` on retrieve operations and to `basic` on list, create, and update operations.

  With `full`, list operations return at most 20 items per page.

  - `"basic"`

    Return the object with `content` set to `null`. The `content_size_bytes` and `content_sha256` fields remain populated, so sync clients can diff without fetching content.

  - `"full"`

    Return the object with `content` populated. On list endpoints, `view=full` caps `limit` at 20.

### Headers

- `"anthropic-version": optional string`

  The version of the Claude API you want to use.

  Read more about versioning and our version history [here](https://platform.claude.com/docs/en/api/versioning?sdk=http).

- `"anthropic-beta": optional array of AnthropicBeta`

  This endpoint is in beta: requests must send `managed-agents-2026-04-01` in this header.

  - `string`

  - `"computer-use-2024-10-22"`

  - `"computer-use-2025-01-24"`

  - `"output-128k-2025-02-19"`

  - `"mcp-client-2025-04-04"`

  - `"mcp-client-2025-11-20"`

  - `"dev-full-thinking-2025-05-14"`

  - `"interleaved-thinking-2025-05-14"`

  - `"code-execution-2025-05-22"`

  - `"context-1m-2025-08-07"`

  - `"context-management-2025-06-27"`

  - `"model-context-window-exceeded-2025-08-26"`

  - `"fast-mode-2026-02-01"`

  - `"output-300k-2026-03-24"`

  - `"user-profiles-2026-03-24"`

  - `"user-profiles-2026-08-18"`

  - `"user-profiles-2026-09-04"`

  - `"advisor-tool-2026-03-01"`

  - `"managed-agents-2026-04-01"`

  - `"dreaming-2026-04-21"`

  - `"thinking-token-count-2026-05-13"`

  - `"server-side-fallback-2026-06-01"`

  - `"server-side-fallback-2026-07-01"`

  - `"fallback-credit-2026-06-01"`

  - `"fallback-credit-2026-07-01"`

  - `"agent-memory-2026-07-22"`

  - `"mid-conversation-tool-changes-2026-07-01"`

  - `"compact-2026-01-12"`

  - `"computer-use-2025-11-24"`

  - `"mcp-tunnels-2026-06-22"`

  - `"structured-outputs-2025-11-13"`

  - `"task-budgets-2026-03-13"`

  - `"thinking-display-updates-2026-08-18"`

  - `"mid-conversation-output-config-2026-07-01"`

  - `"thinking-binding-controls-2026-08-01"`

  - `"mid-conversation-system-clear-at-2026-08-21"`

  - `"compact-2026-09-04"`

  - `"inline-tools-2026-09-15"`

  - `"mcp-client-2026-09-15"`

  - `"ce-plugins-2026-09-01"`

  - `"spend-limit-reads-2026-09-26"`

  - `"telemetry-destinations-2026-08-11"`

  - `"webhooks-2026-10-07"`

  - `"admin-user-sign-out-2026-10-08"`

  - `"message-threads-2026-08-12"`

  - `"analytics-usage-cost-2026-08-24"`

  - `"experimental-claude-tag-2026-10-21"`

  - `"admin-ip-allowlist-2026-10-22"`

  - `"ce-claude-code-managed-settings-2026-10-06"`

  - `"ce-connectors-2026-09-16"`

  - `"ce-project-tags-2026-10-09"`

  - `"efs-2026-10-01"`

  - `"google-managed-data-controls-2026-09-01"`

  - `"mcp-client-2026-11-21"`

  - `"platform-efs-attestation-2026-11-05"`

  - `"resumption-2026-10-08"`

  - `"thinking-display-titles-2026-12-01"`

  - `"user-profiles-billing-2026-10-01"`

### Body parameters

- `content: string or null`

  The UTF-8 text content of the new memory. Pass `""` to create an empty memory.

  The maximum size is 100 kB (102,400 bytes).

- `path: string`

  The path of the new memory, such as `/projects/foo/notes.md`. Paths are case-sensitive.

  A path starts with `/` and has 1 to 20 segments. A segment can't be empty and can't be `.` or `..`. A path can't contain control characters, format characters, or the line and paragraph separators U+2028 and U+2029. It must be in Unicode Normalization Form C and at most 1,024 bytes long.

  minLength: 2, maxLength: 1024, pattern: ^(/[^/ ]+)+$

### Returns

- `BetaManagedAgentsMemory object`

  A text document at a path inside a memory store.

  `content` is `null` when the response uses `view=basic`. `content_size_bytes` and `content_sha256` are always set, so you can detect changes without fetching the content. To retrieve, update, or delete a memory, pass its ID, which stays the same when its path changes.

  See the [memory guide](https://platform.claude.com/docs/en/managed-agents/memory?sdk=http#view-and-edit-memories) to learn more about working with memories.

  - `type: "memory"`

  - `id: string`

    The unique ID of the memory (`mem_...`). It stays the same when the memory's path changes.

    To retrieve, update, or delete the memory, pass this ID.

  - `content_sha256: string`

    Lowercase hex SHA-256 digest of the UTF-8 `content` bytes (64 characters). The server applies no normalization, so clients can compute the same hash locally for staleness checks and as the value for a `content_sha256` precondition on update. Always populated, regardless of `view`.

  - `content_size_bytes: number`

    The size of the memory's `content` in UTF-8 bytes. It is set regardless of `view`.

    format: int32

  - `created_at: string`

    When this memory was created, in RFC 3339 format.

    format: date-time

  - `memory_store_id: string`

    ID of the memory store this memory belongs to (a `memstore_...` value).

  - `memory_version_id: string`

    The ID of the memory version that holds the memory's current content (`memver_...`).

    Memory versions don't have a flag that marks the latest one. Compare their IDs with this field instead.

    See the [memory guide](https://platform.claude.com/docs/en/managed-agents/memory?sdk=http#audit-memory-changes) to learn more about memory versions.

  - `path: string`

    Hierarchical path of the memory within the store, e.g. `/projects/foo/notes.md`. Always starts with `/`. Paths are case-sensitive and unique within a store. Maximum 1,024 bytes.

  - `updated_at: string`

    When the memory was last changed, in RFC 3339.

    To find out who made the change, look at `created_by` on the memory version that `memory_version_id` references.

    format: date-time

  - `content: optional string or null`

    The memory's UTF-8 text content, or `null` when the response uses `view=basic`.

    The maximum size is 100 kB (102,400 bytes).

### Example

```bash
curl https://bedrock.$AWS_REGION.amazonaws.com/anthropic/v1/memory_stores/$MEMORY_STORE_ID/memories \
    -H 'Content-Type: application/json' \
    -H 'anthropic-version: 2026-10-21' \
    -H 'anthropic-beta: managed-agents-2026-04-01' \
    --aws-sigv4 "aws:amz:$AWS_REGION:bedrock" \
    --user "$AWS_ACCESS_KEY_ID:$AWS_SECRET_ACCESS_KEY" \
    -H "x-amz-security-token: $AWS_SESSION_TOKEN" \
    -d '{
          "content": "content",
          "path": "/P"
        }'
```

#### Response (200)

```json
{
  "id": "id",
  "content_sha256": "content_sha256",
  "content_size_bytes": 0,
  "created_at": "2019-12-27T18:11:19.117Z",
  "memory_store_id": "memory_store_id",
  "memory_version_id": "memory_version_id",
  "path": "path",
  "type": "memory",
  "updated_at": "2019-12-27T18:11:19.117Z",
  "content": "content"
}
```

## List Memories

**GET** `/anthropic/v1/memory_stores/{memory_store_id}/memories`

List Memories

### Path parameters

- `memory_store_id: string`

  The ID of the memory store to list memories from (`memstore_...`).

### Query parameters

- `depth: optional number`

  How far below `path_prefix` to list. Defaults to `0`, which lists every memory below the prefix.

  Pass `1` to list only the direct children. Deeper memories are then grouped into `memory_prefix` items.

  format: int32, maximum: 1

- `limit: optional number`

  The maximum number of items to return per page, from 1 to 100. Defaults to 20.

  With `view=full`, a page holds at most 20 items. `memory` and `memory_prefix` items both count toward the limit.

  format: int32

- `page: optional string`

  The `next_page` value from a previous response, to get the next page. Omit it to get the first page.

- `path_prefix: optional string`

  Return only memories whose path starts with this prefix, such as `/notes/`. This value appears in request URLs. Do not include secrets or personally identifiable information.

  Omit it to list the whole store. The prefix must end with `/` and matches whole segments, so `/notes/` matches `/notes/todo.md` but not `/notes-archive/todo.md`.

- `view: optional BetaManagedAgentsMemoryView`

  Whether each memory in the response includes `content`. Defaults to `basic`, which sets it to `null`.

  With `full`, a page holds at most 20 items.

  - `"basic"`

    Return the object with `content` set to `null`. The `content_size_bytes` and `content_sha256` fields remain populated, so sync clients can diff without fetching content.

  - `"full"`

    Return the object with `content` populated. On list endpoints, `view=full` caps `limit` at 20.

### Headers

- `"anthropic-version": optional string`

  The version of the Claude API you want to use.

  Read more about versioning and our version history [here](https://platform.claude.com/docs/en/api/versioning?sdk=http).

- `"anthropic-beta": optional array of AnthropicBeta`

  This endpoint is in beta: requests must send `managed-agents-2026-04-01` in this header.

  - `string`

  - `"computer-use-2024-10-22"`

  - `"computer-use-2025-01-24"`

  - `"output-128k-2025-02-19"`

  - `"mcp-client-2025-04-04"`

  - `"mcp-client-2025-11-20"`

  - `"dev-full-thinking-2025-05-14"`

  - `"interleaved-thinking-2025-05-14"`

  - `"code-execution-2025-05-22"`

  - `"context-1m-2025-08-07"`

  - `"context-management-2025-06-27"`

  - `"model-context-window-exceeded-2025-08-26"`

  - `"fast-mode-2026-02-01"`

  - `"output-300k-2026-03-24"`

  - `"user-profiles-2026-03-24"`

  - `"user-profiles-2026-08-18"`

  - `"user-profiles-2026-09-04"`

  - `"advisor-tool-2026-03-01"`

  - `"managed-agents-2026-04-01"`

  - `"dreaming-2026-04-21"`

  - `"thinking-token-count-2026-05-13"`

  - `"server-side-fallback-2026-06-01"`

  - `"server-side-fallback-2026-07-01"`

  - `"fallback-credit-2026-06-01"`

  - `"fallback-credit-2026-07-01"`

  - `"agent-memory-2026-07-22"`

  - `"mid-conversation-tool-changes-2026-07-01"`

  - `"compact-2026-01-12"`

  - `"computer-use-2025-11-24"`

  - `"mcp-tunnels-2026-06-22"`

  - `"structured-outputs-2025-11-13"`

  - `"task-budgets-2026-03-13"`

  - `"thinking-display-updates-2026-08-18"`

  - `"mid-conversation-output-config-2026-07-01"`

  - `"thinking-binding-controls-2026-08-01"`

  - `"mid-conversation-system-clear-at-2026-08-21"`

  - `"compact-2026-09-04"`

  - `"inline-tools-2026-09-15"`

  - `"mcp-client-2026-09-15"`

  - `"ce-plugins-2026-09-01"`

  - `"spend-limit-reads-2026-09-26"`

  - `"telemetry-destinations-2026-08-11"`

  - `"webhooks-2026-10-07"`

  - `"admin-user-sign-out-2026-10-08"`

  - `"message-threads-2026-08-12"`

  - `"analytics-usage-cost-2026-08-24"`

  - `"experimental-claude-tag-2026-10-21"`

  - `"admin-ip-allowlist-2026-10-22"`

  - `"ce-claude-code-managed-settings-2026-10-06"`

  - `"ce-connectors-2026-09-16"`

  - `"ce-project-tags-2026-10-09"`

  - `"efs-2026-10-01"`

  - `"google-managed-data-controls-2026-09-01"`

  - `"mcp-client-2026-11-21"`

  - `"platform-efs-attestation-2026-11-05"`

  - `"resumption-2026-10-08"`

  - `"thinking-display-titles-2026-12-01"`

  - `"user-profiles-billing-2026-10-01"`

### Returns

- `data: optional array of BetaManagedAgentsMemoryListItem`

  One page of results. Each item is either a `memory` object or, when `depth` was set, a `memory_prefix` rollup marker. Items are returned in a stable, server-defined order.

  - `BetaManagedAgentsMemory object`

    A text document at a path inside a memory store.

    `content` is `null` when the response uses `view=basic`. `content_size_bytes` and `content_sha256` are always set, so you can detect changes without fetching the content. To retrieve, update, or delete a memory, pass its ID, which stays the same when its path changes.

    See the [memory guide](https://platform.claude.com/docs/en/managed-agents/memory?sdk=http#view-and-edit-memories) to learn more about working with memories.

    - `type: "memory"`

    - `id: string`

      The unique ID of the memory (`mem_...`). It stays the same when the memory's path changes.

      To retrieve, update, or delete the memory, pass this ID.

    - `content_sha256: string`

      Lowercase hex SHA-256 digest of the UTF-8 `content` bytes (64 characters). The server applies no normalization, so clients can compute the same hash locally for staleness checks and as the value for a `content_sha256` precondition on update. Always populated, regardless of `view`.

    - `content_size_bytes: number`

      The size of the memory's `content` in UTF-8 bytes. It is set regardless of `view`.

      format: int32

    - `created_at: string`

      When this memory was created, in RFC 3339 format.

      format: date-time

    - `memory_store_id: string`

      ID of the memory store this memory belongs to (a `memstore_...` value).

    - `memory_version_id: string`

      The ID of the memory version that holds the memory's current content (`memver_...`).

      Memory versions don't have a flag that marks the latest one. Compare their IDs with this field instead.

      See the [memory guide](https://platform.claude.com/docs/en/managed-agents/memory?sdk=http#audit-memory-changes) to learn more about memory versions.

    - `path: string`

      Hierarchical path of the memory within the store, e.g. `/projects/foo/notes.md`. Always starts with `/`. Paths are case-sensitive and unique within a store. Maximum 1,024 bytes.

    - `updated_at: string`

      When the memory was last changed, in RFC 3339.

      To find out who made the change, look at `created_by` on the memory version that `memory_version_id` references.

      format: date-time

    - `content: optional string or null`

      The memory's UTF-8 text content, or `null` when the response uses `view=basic`.

      The maximum size is 100 kB (102,400 bytes).

  - `BetaManagedAgentsMemoryPrefix object`

    A directory marker that [List Memories](https://platform.claude.com/docs/en/api/beta/memory_stores/memories/list?sdk=http) returns instead of the memories below the requested `depth`.

    It stands for one or more memories whose paths start with `path`. It isn't a stored object and doesn't have an ID. Each marker counts toward the page `limit`.

    - `type: "memory_prefix"`

    - `path: string`

      The rolled-up path prefix, including a trailing `/` (e.g. `/projects/foo/`). Pass this value as `path_prefix` on a subsequent list call to drill into the directory.

- `next_page: optional string or null`

  The value to pass as `page` to get the next page, or `null` if there are no more results.

### Example

```bash
curl https://bedrock.$AWS_REGION.amazonaws.com/anthropic/v1/memory_stores/$MEMORY_STORE_ID/memories \
    -H 'anthropic-version: 2026-10-21' \
    -H 'anthropic-beta: managed-agents-2026-04-01' \
    --aws-sigv4 "aws:amz:$AWS_REGION:bedrock" \
    --user "$AWS_ACCESS_KEY_ID:$AWS_SECRET_ACCESS_KEY" \
    -H "x-amz-security-token: $AWS_SESSION_TOKEN"
```

#### Response (200)

```json
{
  "data": [
    {
      "id": "mem_011CZkZ9X2dpNyB6YbtxvB6e",
      "content_sha256": "ba7936d94c84d948a2232088f78228f175df6a8353b2d5bc9228eee5794a0024",
      "content_size_bytes": 28,
      "created_at": "2026-03-15T10:00:00Z",
      "memory_store_id": "memstore_01Wf3kQ8tZxB2mVr7HcJ4aNd",
      "memory_version_id": "memver_011CZkZBJq5dWxk9fVLNcPht",
      "path": "/preferences/formatting.md",
      "type": "memory",
      "updated_at": "2026-03-15T10:00:00Z",
      "content": null
    }
  ],
  "next_page": "page_MjAyNS0wNS0xNFQwMDowMDowMFo="
}
```

## Retrieve a Memory

**GET** `/anthropic/v1/memory_stores/{memory_store_id}/memories/{memory_id}`

Retrieve a Memory

### Path parameters

- `memory_store_id: string`

  The ID of the memory store that holds the memory (`memstore_...`).

- `memory_id: string`

  The ID of the memory to retrieve (`mem_...`).

### Query parameters

- `view: optional BetaManagedAgentsMemoryView`

  Whether a `memory` or `memory_version` in the response includes its `content`. Defaults to `full` on retrieve operations and to `basic` on list, create, and update operations.

  With `full`, list operations return at most 20 items per page.

  - `"basic"`

    Return the object with `content` set to `null`. The `content_size_bytes` and `content_sha256` fields remain populated, so sync clients can diff without fetching content.

  - `"full"`

    Return the object with `content` populated. On list endpoints, `view=full` caps `limit` at 20.

### Headers

- `"anthropic-version": optional string`

  The version of the Claude API you want to use.

  Read more about versioning and our version history [here](https://platform.claude.com/docs/en/api/versioning?sdk=http).

- `"anthropic-beta": optional array of AnthropicBeta`

  This endpoint is in beta: requests must send `managed-agents-2026-04-01` in this header.

  - `string`

  - `"computer-use-2024-10-22"`

  - `"computer-use-2025-01-24"`

  - `"output-128k-2025-02-19"`

  - `"mcp-client-2025-04-04"`

  - `"mcp-client-2025-11-20"`

  - `"dev-full-thinking-2025-05-14"`

  - `"interleaved-thinking-2025-05-14"`

  - `"code-execution-2025-05-22"`

  - `"context-1m-2025-08-07"`

  - `"context-management-2025-06-27"`

  - `"model-context-window-exceeded-2025-08-26"`

  - `"fast-mode-2026-02-01"`

  - `"output-300k-2026-03-24"`

  - `"user-profiles-2026-03-24"`

  - `"user-profiles-2026-08-18"`

  - `"user-profiles-2026-09-04"`

  - `"advisor-tool-2026-03-01"`

  - `"managed-agents-2026-04-01"`

  - `"dreaming-2026-04-21"`

  - `"thinking-token-count-2026-05-13"`

  - `"server-side-fallback-2026-06-01"`

  - `"server-side-fallback-2026-07-01"`

  - `"fallback-credit-2026-06-01"`

  - `"fallback-credit-2026-07-01"`

  - `"agent-memory-2026-07-22"`

  - `"mid-conversation-tool-changes-2026-07-01"`

  - `"compact-2026-01-12"`

  - `"computer-use-2025-11-24"`

  - `"mcp-tunnels-2026-06-22"`

  - `"structured-outputs-2025-11-13"`

  - `"task-budgets-2026-03-13"`

  - `"thinking-display-updates-2026-08-18"`

  - `"mid-conversation-output-config-2026-07-01"`

  - `"thinking-binding-controls-2026-08-01"`

  - `"mid-conversation-system-clear-at-2026-08-21"`

  - `"compact-2026-09-04"`

  - `"inline-tools-2026-09-15"`

  - `"mcp-client-2026-09-15"`

  - `"ce-plugins-2026-09-01"`

  - `"spend-limit-reads-2026-09-26"`

  - `"telemetry-destinations-2026-08-11"`

  - `"webhooks-2026-10-07"`

  - `"admin-user-sign-out-2026-10-08"`

  - `"message-threads-2026-08-12"`

  - `"analytics-usage-cost-2026-08-24"`

  - `"experimental-claude-tag-2026-10-21"`

  - `"admin-ip-allowlist-2026-10-22"`

  - `"ce-claude-code-managed-settings-2026-10-06"`

  - `"ce-connectors-2026-09-16"`

  - `"ce-project-tags-2026-10-09"`

  - `"efs-2026-10-01"`

  - `"google-managed-data-controls-2026-09-01"`

  - `"mcp-client-2026-11-21"`

  - `"platform-efs-attestation-2026-11-05"`

  - `"resumption-2026-10-08"`

  - `"thinking-display-titles-2026-12-01"`

  - `"user-profiles-billing-2026-10-01"`

### Returns

- `BetaManagedAgentsMemory object`

  A text document at a path inside a memory store.

  `content` is `null` when the response uses `view=basic`. `content_size_bytes` and `content_sha256` are always set, so you can detect changes without fetching the content. To retrieve, update, or delete a memory, pass its ID, which stays the same when its path changes.

  See the [memory guide](https://platform.claude.com/docs/en/managed-agents/memory?sdk=http#view-and-edit-memories) to learn more about working with memories.

  - `type: "memory"`

  - `id: string`

    The unique ID of the memory (`mem_...`). It stays the same when the memory's path changes.

    To retrieve, update, or delete the memory, pass this ID.

  - `content_sha256: string`

    Lowercase hex SHA-256 digest of the UTF-8 `content` bytes (64 characters). The server applies no normalization, so clients can compute the same hash locally for staleness checks and as the value for a `content_sha256` precondition on update. Always populated, regardless of `view`.

  - `content_size_bytes: number`

    The size of the memory's `content` in UTF-8 bytes. It is set regardless of `view`.

    format: int32

  - `created_at: string`

    When this memory was created, in RFC 3339 format.

    format: date-time

  - `memory_store_id: string`

    ID of the memory store this memory belongs to (a `memstore_...` value).

  - `memory_version_id: string`

    The ID of the memory version that holds the memory's current content (`memver_...`).

    Memory versions don't have a flag that marks the latest one. Compare their IDs with this field instead.

    See the [memory guide](https://platform.claude.com/docs/en/managed-agents/memory?sdk=http#audit-memory-changes) to learn more about memory versions.

  - `path: string`

    Hierarchical path of the memory within the store, e.g. `/projects/foo/notes.md`. Always starts with `/`. Paths are case-sensitive and unique within a store. Maximum 1,024 bytes.

  - `updated_at: string`

    When the memory was last changed, in RFC 3339.

    To find out who made the change, look at `created_by` on the memory version that `memory_version_id` references.

    format: date-time

  - `content: optional string or null`

    The memory's UTF-8 text content, or `null` when the response uses `view=basic`.

    The maximum size is 100 kB (102,400 bytes).

### Example

```bash
curl https://bedrock.$AWS_REGION.amazonaws.com/anthropic/v1/memory_stores/$MEMORY_STORE_ID/memories/$MEMORY_ID \
    -H 'anthropic-version: 2026-10-21' \
    -H 'anthropic-beta: managed-agents-2026-04-01' \
    --aws-sigv4 "aws:amz:$AWS_REGION:bedrock" \
    --user "$AWS_ACCESS_KEY_ID:$AWS_SECRET_ACCESS_KEY" \
    -H "x-amz-security-token: $AWS_SESSION_TOKEN"
```

#### Response (200)

```json
{
  "id": "id",
  "content_sha256": "content_sha256",
  "content_size_bytes": 0,
  "created_at": "2019-12-27T18:11:19.117Z",
  "memory_store_id": "memory_store_id",
  "memory_version_id": "memory_version_id",
  "path": "path",
  "type": "memory",
  "updated_at": "2019-12-27T18:11:19.117Z",
  "content": "content"
}
```

## Update a Memory

**POST** `/anthropic/v1/memory_stores/{memory_store_id}/memories/{memory_id}`

Update a Memory

### Path parameters

- `memory_store_id: string`

  The ID of the memory store that holds the memory (`memstore_...`).

- `memory_id: string`

  The ID of the memory to update (`mem_...`).

### Query parameters

- `view: optional BetaManagedAgentsMemoryView`

  Whether a `memory` or `memory_version` in the response includes its `content`. Defaults to `full` on retrieve operations and to `basic` on list, create, and update operations.

  With `full`, list operations return at most 20 items per page.

  - `"basic"`

    Return the object with `content` set to `null`. The `content_size_bytes` and `content_sha256` fields remain populated, so sync clients can diff without fetching content.

  - `"full"`

    Return the object with `content` populated. On list endpoints, `view=full` caps `limit` at 20.

### Headers

- `"anthropic-version": optional string`

  The version of the Claude API you want to use.

  Read more about versioning and our version history [here](https://platform.claude.com/docs/en/api/versioning?sdk=http).

- `"anthropic-beta": optional array of AnthropicBeta`

  This endpoint is in beta: requests must send `managed-agents-2026-04-01` in this header.

  - `string`

  - `"computer-use-2024-10-22"`

  - `"computer-use-2025-01-24"`

  - `"output-128k-2025-02-19"`

  - `"mcp-client-2025-04-04"`

  - `"mcp-client-2025-11-20"`

  - `"dev-full-thinking-2025-05-14"`

  - `"interleaved-thinking-2025-05-14"`

  - `"code-execution-2025-05-22"`

  - `"context-1m-2025-08-07"`

  - `"context-management-2025-06-27"`

  - `"model-context-window-exceeded-2025-08-26"`

  - `"fast-mode-2026-02-01"`

  - `"output-300k-2026-03-24"`

  - `"user-profiles-2026-03-24"`

  - `"user-profiles-2026-08-18"`

  - `"user-profiles-2026-09-04"`

  - `"advisor-tool-2026-03-01"`

  - `"managed-agents-2026-04-01"`

  - `"dreaming-2026-04-21"`

  - `"thinking-token-count-2026-05-13"`

  - `"server-side-fallback-2026-06-01"`

  - `"server-side-fallback-2026-07-01"`

  - `"fallback-credit-2026-06-01"`

  - `"fallback-credit-2026-07-01"`

  - `"agent-memory-2026-07-22"`

  - `"mid-conversation-tool-changes-2026-07-01"`

  - `"compact-2026-01-12"`

  - `"computer-use-2025-11-24"`

  - `"mcp-tunnels-2026-06-22"`

  - `"structured-outputs-2025-11-13"`

  - `"task-budgets-2026-03-13"`

  - `"thinking-display-updates-2026-08-18"`

  - `"mid-conversation-output-config-2026-07-01"`

  - `"thinking-binding-controls-2026-08-01"`

  - `"mid-conversation-system-clear-at-2026-08-21"`

  - `"compact-2026-09-04"`

  - `"inline-tools-2026-09-15"`

  - `"mcp-client-2026-09-15"`

  - `"ce-plugins-2026-09-01"`

  - `"spend-limit-reads-2026-09-26"`

  - `"telemetry-destinations-2026-08-11"`

  - `"webhooks-2026-10-07"`

  - `"admin-user-sign-out-2026-10-08"`

  - `"message-threads-2026-08-12"`

  - `"analytics-usage-cost-2026-08-24"`

  - `"experimental-claude-tag-2026-10-21"`

  - `"admin-ip-allowlist-2026-10-22"`

  - `"ce-claude-code-managed-settings-2026-10-06"`

  - `"ce-connectors-2026-09-16"`

  - `"ce-project-tags-2026-10-09"`

  - `"efs-2026-10-01"`

  - `"google-managed-data-controls-2026-09-01"`

  - `"mcp-client-2026-11-21"`

  - `"platform-efs-attestation-2026-11-05"`

  - `"resumption-2026-10-08"`

  - `"thinking-display-titles-2026-12-01"`

  - `"user-profiles-billing-2026-10-01"`

### Body parameters

- `content: optional string or null`

  New UTF-8 text content for the memory. Maximum 100 kB (102,400 bytes). Omit to leave the content unchanged (e.g., for a rename-only update).

- `path: optional string or null`

  The new path of the memory, which renames it. Omit it to keep the current path.

  The memory keeps its `id`. A path starts with `/` and has 1 to 20 segments. A segment can't be empty and can't be `.` or `..`. A path can't contain control characters, format characters, or the line and paragraph separators U+2028 and U+2029. It must be in Unicode Normalization Form C and at most 1,024 bytes long. Paths are case-sensitive.

  minLength: 2, maxLength: 1024, pattern: ^(/[^/ ]+)+$

- `precondition: optional BetaManagedAgentsPrecondition`

  The condition that the memory must meet for the update to apply. Omit it to update unconditionally.

  If the condition fails, the request fails with HTTP status 409.

  - `type: "content_sha256"`

  - `content_sha256: optional string`

    Expected `content_sha256` of the stored memory (64 lowercase hexadecimal characters). Typically the `content_sha256` returned by a prior read or list call. Because the server applies no content normalization, clients can also compute this locally as the SHA-256 of the UTF-8 content bytes.

    pattern: ^[a-f0-9]{64}$

### Returns

- `BetaManagedAgentsMemory object`

  A text document at a path inside a memory store.

  `content` is `null` when the response uses `view=basic`. `content_size_bytes` and `content_sha256` are always set, so you can detect changes without fetching the content. To retrieve, update, or delete a memory, pass its ID, which stays the same when its path changes.

  See the [memory guide](https://platform.claude.com/docs/en/managed-agents/memory?sdk=http#view-and-edit-memories) to learn more about working with memories.

  - `type: "memory"`

  - `id: string`

    The unique ID of the memory (`mem_...`). It stays the same when the memory's path changes.

    To retrieve, update, or delete the memory, pass this ID.

  - `content_sha256: string`

    Lowercase hex SHA-256 digest of the UTF-8 `content` bytes (64 characters). The server applies no normalization, so clients can compute the same hash locally for staleness checks and as the value for a `content_sha256` precondition on update. Always populated, regardless of `view`.

  - `content_size_bytes: number`

    The size of the memory's `content` in UTF-8 bytes. It is set regardless of `view`.

    format: int32

  - `created_at: string`

    When this memory was created, in RFC 3339 format.

    format: date-time

  - `memory_store_id: string`

    ID of the memory store this memory belongs to (a `memstore_...` value).

  - `memory_version_id: string`

    The ID of the memory version that holds the memory's current content (`memver_...`).

    Memory versions don't have a flag that marks the latest one. Compare their IDs with this field instead.

    See the [memory guide](https://platform.claude.com/docs/en/managed-agents/memory?sdk=http#audit-memory-changes) to learn more about memory versions.

  - `path: string`

    Hierarchical path of the memory within the store, e.g. `/projects/foo/notes.md`. Always starts with `/`. Paths are case-sensitive and unique within a store. Maximum 1,024 bytes.

  - `updated_at: string`

    When the memory was last changed, in RFC 3339.

    To find out who made the change, look at `created_by` on the memory version that `memory_version_id` references.

    format: date-time

  - `content: optional string or null`

    The memory's UTF-8 text content, or `null` when the response uses `view=basic`.

    The maximum size is 100 kB (102,400 bytes).

### Example

```bash
curl https://bedrock.$AWS_REGION.amazonaws.com/anthropic/v1/memory_stores/$MEMORY_STORE_ID/memories/$MEMORY_ID \
    -H 'Content-Type: application/json' \
    -H 'anthropic-version: 2026-10-21' \
    -H 'anthropic-beta: managed-agents-2026-04-01' \
    --aws-sigv4 "aws:amz:$AWS_REGION:bedrock" \
    --user "$AWS_ACCESS_KEY_ID:$AWS_SECRET_ACCESS_KEY" \
    -H "x-amz-security-token: $AWS_SESSION_TOKEN" \
    -d '{}'
```

#### Response (200)

```json
{
  "id": "id",
  "content_sha256": "content_sha256",
  "content_size_bytes": 0,
  "created_at": "2019-12-27T18:11:19.117Z",
  "memory_store_id": "memory_store_id",
  "memory_version_id": "memory_version_id",
  "path": "path",
  "type": "memory",
  "updated_at": "2019-12-27T18:11:19.117Z",
  "content": "content"
}
```

## Delete a Memory

**DELETE** `/anthropic/v1/memory_stores/{memory_store_id}/memories/{memory_id}`

Delete a Memory

### Path parameters

- `memory_store_id: string`

  The ID of the memory store that holds the memory (`memstore_...`).

- `memory_id: string`

  The ID of the memory to delete (`mem_...`).

### Query parameters

- `expected_content_sha256: optional string`

  Delete the memory only if its current `content_sha256` equals this value, given as 64 lowercase hexadecimal characters. Omit it to delete unconditionally. If the hashes differ, the request fails with HTTP status 409 and nothing is deleted.

### Headers

- `"anthropic-version": optional string`

  The version of the Claude API you want to use.

  Read more about versioning and our version history [here](https://platform.claude.com/docs/en/api/versioning?sdk=http).

- `"anthropic-beta": optional array of AnthropicBeta`

  This endpoint is in beta: requests must send `managed-agents-2026-04-01` in this header.

  - `string`

  - `"computer-use-2024-10-22"`

  - `"computer-use-2025-01-24"`

  - `"output-128k-2025-02-19"`

  - `"mcp-client-2025-04-04"`

  - `"mcp-client-2025-11-20"`

  - `"dev-full-thinking-2025-05-14"`

  - `"interleaved-thinking-2025-05-14"`

  - `"code-execution-2025-05-22"`

  - `"context-1m-2025-08-07"`

  - `"context-management-2025-06-27"`

  - `"model-context-window-exceeded-2025-08-26"`

  - `"fast-mode-2026-02-01"`

  - `"output-300k-2026-03-24"`

  - `"user-profiles-2026-03-24"`

  - `"user-profiles-2026-08-18"`

  - `"user-profiles-2026-09-04"`

  - `"advisor-tool-2026-03-01"`

  - `"managed-agents-2026-04-01"`

  - `"dreaming-2026-04-21"`

  - `"thinking-token-count-2026-05-13"`

  - `"server-side-fallback-2026-06-01"`

  - `"server-side-fallback-2026-07-01"`

  - `"fallback-credit-2026-06-01"`

  - `"fallback-credit-2026-07-01"`

  - `"agent-memory-2026-07-22"`

  - `"mid-conversation-tool-changes-2026-07-01"`

  - `"compact-2026-01-12"`

  - `"computer-use-2025-11-24"`

  - `"mcp-tunnels-2026-06-22"`

  - `"structured-outputs-2025-11-13"`

  - `"task-budgets-2026-03-13"`

  - `"thinking-display-updates-2026-08-18"`

  - `"mid-conversation-output-config-2026-07-01"`

  - `"thinking-binding-controls-2026-08-01"`

  - `"mid-conversation-system-clear-at-2026-08-21"`

  - `"compact-2026-09-04"`

  - `"inline-tools-2026-09-15"`

  - `"mcp-client-2026-09-15"`

  - `"ce-plugins-2026-09-01"`

  - `"spend-limit-reads-2026-09-26"`

  - `"telemetry-destinations-2026-08-11"`

  - `"webhooks-2026-10-07"`

  - `"admin-user-sign-out-2026-10-08"`

  - `"message-threads-2026-08-12"`

  - `"analytics-usage-cost-2026-08-24"`

  - `"experimental-claude-tag-2026-10-21"`

  - `"admin-ip-allowlist-2026-10-22"`

  - `"ce-claude-code-managed-settings-2026-10-06"`

  - `"ce-connectors-2026-09-16"`

  - `"ce-project-tags-2026-10-09"`

  - `"efs-2026-10-01"`

  - `"google-managed-data-controls-2026-09-01"`

  - `"mcp-client-2026-11-21"`

  - `"platform-efs-attestation-2026-11-05"`

  - `"resumption-2026-10-08"`

  - `"thinking-display-titles-2026-12-01"`

  - `"user-profiles-billing-2026-10-01"`

### Returns

- `BetaManagedAgentsDeletedMemory object`

  The confirmation that [Delete a Memory](https://platform.claude.com/docs/en/api/beta/memory_stores/memories/delete?sdk=http) returns.

  Deleting a memory doesn't delete its versions. [List Memory Versions](https://platform.claude.com/docs/en/api/beta/memory_stores/memory_versions/list?sdk=http) returns them while they are retained: each version is kept for at least the version retention period after it was written, unless the store itself is deleted.

  See the [memory guide](https://platform.claude.com/docs/en/managed-agents/memory?sdk=http#audit-memory-changes) to learn more about how long versions are kept.

  - `type: "memory_deleted"`

  - `memory_id: string`

    ID of the deleted memory (a `mem_...` value).

  - `id: string`

    **Deprecated**: Use `memory_id` instead.

    ID of the deleted memory (a `mem_...` value).

### Example

```bash
curl https://bedrock.$AWS_REGION.amazonaws.com/anthropic/v1/memory_stores/$MEMORY_STORE_ID/memories/$MEMORY_ID \
    -X DELETE \
    -H 'anthropic-version: 2026-10-21' \
    -H 'anthropic-beta: managed-agents-2026-04-01' \
    --aws-sigv4 "aws:amz:$AWS_REGION:bedrock" \
    --user "$AWS_ACCESS_KEY_ID:$AWS_SECRET_ACCESS_KEY" \
    -H "x-amz-security-token: $AWS_SESSION_TOKEN"
```

#### Response (200)

```json
{
  "id": "id",
  "memory_id": "memory_id",
  "type": "memory_deleted"
}
```