---
title: Memories
url: https://platform.claude.com/docs/en/api/beta/memory_stores/memories
---

# Memories

See the [Amazon Bedrock version](/docs/en/api/http/beta/bedrock/memory_stores/memories.md) of this page.

## Create a Memory

**POST** `/v1/memory_stores/{memory_store_id}/memories`

Create a Memory

### Path parameters

- `memory_store_id: string`

  The ID of the memory store to create the memory in (`memstore_...`).

### Query parameters

- `view: optional BetaManagedAgentsMemoryView`

  Whether a `memory` or `memory_version` in the response includes its `content`. Defaults to `full` on retrieve operations and to `basic` on list, create, and update operations.

  With `full`, list operations return at most 20 items per page.

  - `"basic"`

    Return the object with `content` set to `null`. The `content_size_bytes` and `content_sha256` fields remain populated, so sync clients can diff without fetching content.

  - `"full"`

    Return the object with `content` populated. On list endpoints, `view=full` caps `limit` at 20.

### Headers

- `"anthropic-version": optional string`

  The version of the Claude API you want to use.

  Read more about versioning and our version history [here](https://platform.claude.com/docs/en/api/versioning?sdk=http).

- `"anthropic-beta": optional array of AnthropicBeta`

  This endpoint is in beta: requests must send `agent-memory-2026-07-22` or `managed-agents-2026-04-01` in this header.

  - `string`

  - `"computer-use-2024-10-22"`

  - `"computer-use-2025-01-24"`

  - `"output-128k-2025-02-19"`

  - `"mcp-client-2025-04-04"`

  - `"mcp-client-2025-11-20"`

  - `"dev-full-thinking-2025-05-14"`

  - `"interleaved-thinking-2025-05-14"`

  - `"code-execution-2025-05-22"`

  - `"context-1m-2025-08-07"`

  - `"context-management-2025-06-27"`

  - `"model-context-window-exceeded-2025-08-26"`

  - `"fast-mode-2026-02-01"`

  - `"output-300k-2026-03-24"`

  - `"user-profiles-2026-03-24"`

  - `"user-profiles-2026-08-18"`

  - `"user-profiles-2026-09-04"`

  - `"advisor-tool-2026-03-01"`

  - `"managed-agents-2026-04-01"`

  - `"dreaming-2026-04-21"`

  - `"thinking-token-count-2026-05-13"`

  - `"server-side-fallback-2026-06-01"`

  - `"server-side-fallback-2026-07-01"`

  - `"fallback-credit-2026-06-01"`

  - `"fallback-credit-2026-07-01"`

  - `"agent-memory-2026-07-22"`

  - `"mid-conversation-tool-changes-2026-07-01"`

  - `"compact-2026-01-12"`

  - `"computer-use-2025-11-24"`

  - `"mcp-tunnels-2026-06-22"`

  - `"structured-outputs-2025-11-13"`

  - `"task-budgets-2026-03-13"`

  - `"thinking-display-updates-2026-08-18"`

  - `"mid-conversation-output-config-2026-07-01"`

  - `"thinking-binding-controls-2026-08-01"`

  - `"mid-conversation-system-clear-at-2026-08-21"`

  - `"compact-2026-09-04"`

  - `"inline-tools-2026-09-15"`

  - `"mcp-client-2026-09-15"`

  - `"ce-plugins-2026-09-01"`

  - `"spend-limit-reads-2026-09-26"`

  - `"telemetry-destinations-2026-08-11"`

  - `"webhooks-2026-10-07"`

  - `"admin-user-sign-out-2026-10-08"`

  - `"message-threads-2026-08-12"`

  - `"analytics-usage-cost-2026-08-24"`

  - `"experimental-claude-tag-2026-10-21"`

  - `"admin-ip-allowlist-2026-10-22"`

  - `"ce-claude-code-managed-settings-2026-10-06"`

  - `"ce-connectors-2026-09-16"`

  - `"ce-project-tags-2026-10-09"`

  - `"efs-2026-10-01"`

  - `"google-managed-data-controls-2026-09-01"`

  - `"mcp-client-2026-11-21"`

  - `"platform-efs-attestation-2026-11-05"`

  - `"resumption-2026-10-08"`

  - `"thinking-display-titles-2026-12-01"`

  - `"user-profiles-billing-2026-10-01"`

- `"anthropic-workspace-id": optional string`

  Optional header to select the Workspace for this request. The value is a Workspace ID (for example, `wrkspc_011CZkZaBF1tNoB5wlCeusgy`).

  Only needed for credentials that can act on more than one Workspace. A credential that belongs to a specific Workspace may omit it; if sent, it must match that Workspace.

### Body parameters

- `content: string or null`

  The UTF-8 text content of the new memory. Pass `""` to create an empty memory.

  The maximum size is 100 kB (102,400 bytes).

- `path: string`

  The path of the new memory, such as `/projects/foo/notes.md`. Paths are case-sensitive.

  A path starts with `/` and has 1 to 20 segments. A segment can't be empty and can't be `.` or `..`. A path can't contain control characters, format characters, or the line and paragraph separators U+2028 and U+2029. It must be in Unicode Normalization Form C and at most 1,024 bytes long.

  minLength: 2, maxLength: 1024, pattern: ^(/[^/ ]+)+$

### Returns

- `BetaManagedAgentsMemory object`

  A text document at a path inside a memory store.

  `content` is `null` when the response uses `view=basic`. `content_size_bytes` and `content_sha256` are always set, so you can detect changes without fetching the content. To retrieve, update, or delete a memory, pass its ID, which stays the same when its path changes.

  See the [memory guide](https://platform.claude.com/docs/en/managed-agents/memory?sdk=http#view-and-edit-memories) to learn more about working with memories.

  - `type: "memory"`

  - `id: string`

    The unique ID of the memory (`mem_...`). It stays the same when the memory's path changes.

    To retrieve, update, or delete the memory, pass this ID.

  - `content_sha256: string`

    Lowercase hex SHA-256 digest of the UTF-8 `content` bytes (64 characters). The server applies no normalization, so clients can compute the same hash locally for staleness checks and as the value for a `content_sha256` precondition on update. Always populated, regardless of `view`.

  - `content_size_bytes: number`

    The size of the memory's `content` in UTF-8 bytes. It is set regardless of `view`.

    format: int32

  - `created_at: string`

    When this memory was created, in RFC 3339 format.

    format: date-time

  - `memory_store_id: string`

    ID of the memory store this memory belongs to (a `memstore_...` value).

  - `memory_version_id: string`

    The ID of the memory version that holds the memory's current content (`memver_...`).

    Memory versions don't have a flag that marks the latest one. Compare their IDs with this field instead.

    See the [memory guide](https://platform.claude.com/docs/en/managed-agents/memory?sdk=http#audit-memory-changes) to learn more about memory versions.

  - `path: string`

    Hierarchical path of the memory within the store, e.g. `/projects/foo/notes.md`. Always starts with `/`. Paths are case-sensitive and unique within a store. Maximum 1,024 bytes.

  - `updated_at: string`

    When the memory was last changed, in RFC 3339.

    To find out who made the change, look at `created_by` on the memory version that `memory_version_id` references.

    format: date-time

  - `content: optional string or null`

    The memory's UTF-8 text content, or `null` when the response uses `view=basic`.

    The maximum size is 100 kB (102,400 bytes).

### Example

```bash
curl https://api.anthropic.com/v1/memory_stores/$MEMORY_STORE_ID/memories \
    -H 'Content-Type: application/json' \
    -H 'anthropic-version: 2026-10-21' \
    -H 'anthropic-beta: agent-memory-2026-07-22' \
    -H "Authorization: Bearer $ANTHROPIC_API_KEY" \
    -d '{
          "content": "content",
          "path": "/P"
        }'
```

#### Response (200)

```json
{
  "id": "id",
  "content_sha256": "content_sha256",
  "content_size_bytes": 0,
  "created_at": "2019-12-27T18:11:19.117Z",
  "memory_store_id": "memory_store_id",
  "memory_version_id": "memory_version_id",
  "path": "path",
  "type": "memory",
  "updated_at": "2019-12-27T18:11:19.117Z",
  "content": "content"
}
```

### Example (Claude Platform on AWS)

```bash
curl https://aws-external-anthropic.$AWS_REGION.api.aws/v1/memory_stores/$MEMORY_STORE_ID/memories \
    -H 'Content-Type: application/json' \
    -H 'anthropic-version: 2026-10-21' \
    -H 'anthropic-beta: agent-memory-2026-07-22' \
    --aws-sigv4 "aws:amz:$AWS_REGION:aws-external-anthropic" \
    --user "$AWS_ACCESS_KEY_ID:$AWS_SECRET_ACCESS_KEY" \
    -H "x-amz-security-token: $AWS_SESSION_TOKEN" \
    -H "anthropic-workspace-id: $ANTHROPIC_AWS_WORKSPACE_ID" \
    -d '{
          "content": "content",
          "path": "/P"
        }'
```

### Example (Google Cloud, Anthropic managed)

```bash
curl https://claude.googleapis.com/v1/projects/$ANTHROPIC_GOOGLE_CLOUD_PROJECT/locations/global/workspaces/$ANTHROPIC_GOOGLE_CLOUD_WORKSPACE_ID/invoke/v1/memory_stores/$MEMORY_STORE_ID/memories \
    -H 'Content-Type: application/json' \
    -H 'anthropic-version: 2026-10-21' \
    -H 'anthropic-beta: agent-memory-2026-07-22' \
    -H "Authorization: Bearer $(gcloud auth application-default print-access-token)" \
    -d '{
          "content": "content",
          "path": "/P"
        }'
```

## List Memories

**GET** `/v1/memory_stores/{memory_store_id}/memories`

List Memories

### Path parameters

- `memory_store_id: string`

  The ID of the memory store to list memories from (`memstore_...`).

### Query parameters

- `depth: optional number`

  How far below `path_prefix` to list. Defaults to `0`, which lists every memory below the prefix.

  Pass `1` to list only the direct children. Deeper memories are then grouped into `memory_prefix` items.

  format: int32, maximum: 1

- `limit: optional number`

  The maximum number of items to return per page, from 1 to 100. Defaults to 20.

  With `view=full`, a page holds at most 20 items. `memory` and `memory_prefix` items both count toward the limit.

  format: int32

- `page: optional string`

  The `next_page` value from a previous response, to get the next page. Omit it to get the first page.

- `path_prefix: optional string`

  Return only memories whose path starts with this prefix, such as `/notes/`. This value appears in request URLs. Do not include secrets or personally identifiable information.

  Omit it to list the whole store. The prefix must end with `/` and matches whole segments, so `/notes/` matches `/notes/todo.md` but not `/notes-archive/todo.md`.

- `view: optional BetaManagedAgentsMemoryView`

  Whether each memory in the response includes `content`. Defaults to `basic`, which sets it to `null`.

  With `full`, a page holds at most 20 items.

  - `"basic"`

    Return the object with `content` set to `null`. The `content_size_bytes` and `content_sha256` fields remain populated, so sync clients can diff without fetching content.

  - `"full"`

    Return the object with `content` populated. On list endpoints, `view=full` caps `limit` at 20.

### Headers

- `"anthropic-version": optional string`

  The version of the Claude API you want to use.

  Read more about versioning and our version history [here](https://platform.claude.com/docs/en/api/versioning?sdk=http).

- `"anthropic-beta": optional array of AnthropicBeta`

  This endpoint is in beta: requests must send `agent-memory-2026-07-22` or `managed-agents-2026-04-01` in this header.

  - `string`

  - `"computer-use-2024-10-22"`

  - `"computer-use-2025-01-24"`

  - `"output-128k-2025-02-19"`

  - `"mcp-client-2025-04-04"`

  - `"mcp-client-2025-11-20"`

  - `"dev-full-thinking-2025-05-14"`

  - `"interleaved-thinking-2025-05-14"`

  - `"code-execution-2025-05-22"`

  - `"context-1m-2025-08-07"`

  - `"context-management-2025-06-27"`

  - `"model-context-window-exceeded-2025-08-26"`

  - `"fast-mode-2026-02-01"`

  - `"output-300k-2026-03-24"`

  - `"user-profiles-2026-03-24"`

  - `"user-profiles-2026-08-18"`

  - `"user-profiles-2026-09-04"`

  - `"advisor-tool-2026-03-01"`

  - `"managed-agents-2026-04-01"`

  - `"dreaming-2026-04-21"`

  - `"thinking-token-count-2026-05-13"`

  - `"server-side-fallback-2026-06-01"`

  - `"server-side-fallback-2026-07-01"`

  - `"fallback-credit-2026-06-01"`

  - `"fallback-credit-2026-07-01"`

  - `"agent-memory-2026-07-22"`

  - `"mid-conversation-tool-changes-2026-07-01"`

  - `"compact-2026-01-12"`

  - `"computer-use-2025-11-24"`

  - `"mcp-tunnels-2026-06-22"`

  - `"structured-outputs-2025-11-13"`

  - `"task-budgets-2026-03-13"`

  - `"thinking-display-updates-2026-08-18"`

  - `"mid-conversation-output-config-2026-07-01"`

  - `"thinking-binding-controls-2026-08-01"`

  - `"mid-conversation-system-clear-at-2026-08-21"`

  - `"compact-2026-09-04"`

  - `"inline-tools-2026-09-15"`

  - `"mcp-client-2026-09-15"`

  - `"ce-plugins-2026-09-01"`

  - `"spend-limit-reads-2026-09-26"`

  - `"telemetry-destinations-2026-08-11"`

  - `"webhooks-2026-10-07"`

  - `"admin-user-sign-out-2026-10-08"`

  - `"message-threads-2026-08-12"`

  - `"analytics-usage-cost-2026-08-24"`

  - `"experimental-claude-tag-2026-10-21"`

  - `"admin-ip-allowlist-2026-10-22"`

  - `"ce-claude-code-managed-settings-2026-10-06"`

  - `"ce-connectors-2026-09-16"`

  - `"ce-project-tags-2026-10-09"`

  - `"efs-2026-10-01"`

  - `"google-managed-data-controls-2026-09-01"`

  - `"mcp-client-2026-11-21"`

  - `"platform-efs-attestation-2026-11-05"`

  - `"resumption-2026-10-08"`

  - `"thinking-display-titles-2026-12-01"`

  - `"user-profiles-billing-2026-10-01"`

- `"anthropic-workspace-id": optional string`

  Optional header to select the Workspace for this request. The value is a Workspace ID (for example, `wrkspc_011CZkZaBF1tNoB5wlCeusgy`).

  Only needed for credentials that can act on more than one Workspace. A credential that belongs to a specific Workspace may omit it; if sent, it must match that Workspace.

### Returns

- `data: optional array of BetaManagedAgentsMemoryListItem`

  One page of results. Each item is either a `memory` object or, when `depth` was set, a `memory_prefix` rollup marker. Items are returned in a stable, server-defined order.

  - `BetaManagedAgentsMemory object`

    A text document at a path inside a memory store.

    `content` is `null` when the response uses `view=basic`. `content_size_bytes` and `content_sha256` are always set, so you can detect changes without fetching the content. To retrieve, update, or delete a memory, pass its ID, which stays the same when its path changes.

    See the [memory guide](https://platform.claude.com/docs/en/managed-agents/memory?sdk=http#view-and-edit-memories) to learn more about working with memories.

    - `type: "memory"`

    - `id: string`

      The unique ID of the memory (`mem_...`). It stays the same when the memory's path changes.

      To retrieve, update, or delete the memory, pass this ID.

    - `content_sha256: string`

      Lowercase hex SHA-256 digest of the UTF-8 `content` bytes (64 characters). The server applies no normalization, so clients can compute the same hash locally for staleness checks and as the value for a `content_sha256` precondition on update. Always populated, regardless of `view`.

    - `content_size_bytes: number`

      The size of the memory's `content` in UTF-8 bytes. It is set regardless of `view`.

      format: int32

    - `created_at: string`

      When this memory was created, in RFC 3339 format.

      format: date-time

    - `memory_store_id: string`

      ID of the memory store this memory belongs to (a `memstore_...` value).

    - `memory_version_id: string`

      The ID of the memory version that holds the memory's current content (`memver_...`).

      Memory versions don't have a flag that marks the latest one. Compare their IDs with this field instead.

      See the [memory guide](https://platform.claude.com/docs/en/managed-agents/memory?sdk=http#audit-memory-changes) to learn more about memory versions.

    - `path: string`

      Hierarchical path of the memory within the store, e.g. `/projects/foo/notes.md`. Always starts with `/`. Paths are case-sensitive and unique within a store. Maximum 1,024 bytes.

    - `updated_at: string`

      When the memory was last changed, in RFC 3339.

      To find out who made the change, look at `created_by` on the memory version that `memory_version_id` references.

      format: date-time

    - `content: optional string or null`

      The memory's UTF-8 text content, or `null` when the response uses `view=basic`.

      The maximum size is 100 kB (102,400 bytes).

  - `BetaManagedAgentsMemoryPrefix object`

    A directory marker that [List Memories](https://platform.claude.com/docs/en/api/beta/memory_stores/memories/list?sdk=http) returns instead of the memories below the requested `depth`.

    It stands for one or more memories whose paths start with `path`. It isn't a stored object and doesn't have an ID. Each marker counts toward the page `limit`.

    - `type: "memory_prefix"`

    - `path: string`

      The rolled-up path prefix, including a trailing `/` (e.g. `/projects/foo/`). Pass this value as `path_prefix` on a subsequent list call to drill into the directory.

- `next_page: optional string or null`

  The value to pass as `page` to get the next page, or `null` if there are no more results.

### Example

```bash
curl https://api.anthropic.com/v1/memory_stores/$MEMORY_STORE_ID/memories \
    -H 'anthropic-version: 2026-10-21' \
    -H 'anthropic-beta: agent-memory-2026-07-22' \
    -H "Authorization: Bearer $ANTHROPIC_API_KEY"
```

#### Response (200)

```json
{
  "data": [
    {
      "id": "mem_011CZkZ9X2dpNyB6YbtxvB6e",
      "content_sha256": "ba7936d94c84d948a2232088f78228f175df6a8353b2d5bc9228eee5794a0024",
      "content_size_bytes": 28,
      "created_at": "2026-03-15T10:00:00Z",
      "memory_store_id": "memstore_01Wf3kQ8tZxB2mVr7HcJ4aNd",
      "memory_version_id": "memver_011CZkZBJq5dWxk9fVLNcPht",
      "path": "/preferences/formatting.md",
      "type": "memory",
      "updated_at": "2026-03-15T10:00:00Z",
      "content": null
    }
  ],
  "next_page": "page_MjAyNS0wNS0xNFQwMDowMDowMFo="
}
```

### Example (Claude Platform on AWS)

```bash
curl https://aws-external-anthropic.$AWS_REGION.api.aws/v1/memory_stores/$MEMORY_STORE_ID/memories \
    -H 'anthropic-version: 2026-10-21' \
    -H 'anthropic-beta: agent-memory-2026-07-22' \
    --aws-sigv4 "aws:amz:$AWS_REGION:aws-external-anthropic" \
    --user "$AWS_ACCESS_KEY_ID:$AWS_SECRET_ACCESS_KEY" \
    -H "x-amz-security-token: $AWS_SESSION_TOKEN" \
    -H "anthropic-workspace-id: $ANTHROPIC_AWS_WORKSPACE_ID"
```

### Example (Google Cloud, Anthropic managed)

```bash
curl https://claude.googleapis.com/v1/projects/$ANTHROPIC_GOOGLE_CLOUD_PROJECT/locations/global/workspaces/$ANTHROPIC_GOOGLE_CLOUD_WORKSPACE_ID/invoke/v1/memory_stores/$MEMORY_STORE_ID/memories \
    -H 'anthropic-version: 2026-10-21' \
    -H 'anthropic-beta: agent-memory-2026-07-22' \
    -H "Authorization: Bearer $(gcloud auth application-default print-access-token)"
```

## Retrieve a Memory

**GET** `/v1/memory_stores/{memory_store_id}/memories/{memory_id}`

Retrieve a Memory

### Path parameters

- `memory_store_id: string`

  The ID of the memory store that holds the memory (`memstore_...`).

- `memory_id: string`

  The ID of the memory to retrieve (`mem_...`).

### Query parameters

- `view: optional BetaManagedAgentsMemoryView`

  Whether a `memory` or `memory_version` in the response includes its `content`. Defaults to `full` on retrieve operations and to `basic` on list, create, and update operations.

  With `full`, list operations return at most 20 items per page.

  - `"basic"`

    Return the object with `content` set to `null`. The `content_size_bytes` and `content_sha256` fields remain populated, so sync clients can diff without fetching content.

  - `"full"`

    Return the object with `content` populated. On list endpoints, `view=full` caps `limit` at 20.

### Headers

- `"anthropic-version": optional string`

  The version of the Claude API you want to use.

  Read more about versioning and our version history [here](https://platform.claude.com/docs/en/api/versioning?sdk=http).

- `"anthropic-beta": optional array of AnthropicBeta`

  This endpoint is in beta: requests must send `agent-memory-2026-07-22` or `managed-agents-2026-04-01` in this header.

  - `string`

  - `"computer-use-2024-10-22"`

  - `"computer-use-2025-01-24"`

  - `"output-128k-2025-02-19"`

  - `"mcp-client-2025-04-04"`

  - `"mcp-client-2025-11-20"`

  - `"dev-full-thinking-2025-05-14"`

  - `"interleaved-thinking-2025-05-14"`

  - `"code-execution-2025-05-22"`

  - `"context-1m-2025-08-07"`

  - `"context-management-2025-06-27"`

  - `"model-context-window-exceeded-2025-08-26"`

  - `"fast-mode-2026-02-01"`

  - `"output-300k-2026-03-24"`

  - `"user-profiles-2026-03-24"`

  - `"user-profiles-2026-08-18"`

  - `"user-profiles-2026-09-04"`

  - `"advisor-tool-2026-03-01"`

  - `"managed-agents-2026-04-01"`

  - `"dreaming-2026-04-21"`

  - `"thinking-token-count-2026-05-13"`

  - `"server-side-fallback-2026-06-01"`

  - `"server-side-fallback-2026-07-01"`

  - `"fallback-credit-2026-06-01"`

  - `"fallback-credit-2026-07-01"`

  - `"agent-memory-2026-07-22"`

  - `"mid-conversation-tool-changes-2026-07-01"`

  - `"compact-2026-01-12"`

  - `"computer-use-2025-11-24"`

  - `"mcp-tunnels-2026-06-22"`

  - `"structured-outputs-2025-11-13"`

  - `"task-budgets-2026-03-13"`

  - `"thinking-display-updates-2026-08-18"`

  - `"mid-conversation-output-config-2026-07-01"`

  - `"thinking-binding-controls-2026-08-01"`

  - `"mid-conversation-system-clear-at-2026-08-21"`

  - `"compact-2026-09-04"`

  - `"inline-tools-2026-09-15"`

  - `"mcp-client-2026-09-15"`

  - `"ce-plugins-2026-09-01"`

  - `"spend-limit-reads-2026-09-26"`

  - `"telemetry-destinations-2026-08-11"`

  - `"webhooks-2026-10-07"`

  - `"admin-user-sign-out-2026-10-08"`

  - `"message-threads-2026-08-12"`

  - `"analytics-usage-cost-2026-08-24"`

  - `"experimental-claude-tag-2026-10-21"`

  - `"admin-ip-allowlist-2026-10-22"`

  - `"ce-claude-code-managed-settings-2026-10-06"`

  - `"ce-connectors-2026-09-16"`

  - `"ce-project-tags-2026-10-09"`

  - `"efs-2026-10-01"`

  - `"google-managed-data-controls-2026-09-01"`

  - `"mcp-client-2026-11-21"`

  - `"platform-efs-attestation-2026-11-05"`

  - `"resumption-2026-10-08"`

  - `"thinking-display-titles-2026-12-01"`

  - `"user-profiles-billing-2026-10-01"`

- `"anthropic-workspace-id": optional string`

  Optional header to select the Workspace for this request. The value is a Workspace ID (for example, `wrkspc_011CZkZaBF1tNoB5wlCeusgy`).

  Only needed for credentials that can act on more than one Workspace. A credential that belongs to a specific Workspace may omit it; if sent, it must match that Workspace.

### Returns

- `BetaManagedAgentsMemory object`

  A text document at a path inside a memory store.

  `content` is `null` when the response uses `view=basic`. `content_size_bytes` and `content_sha256` are always set, so you can detect changes without fetching the content. To retrieve, update, or delete a memory, pass its ID, which stays the same when its path changes.

  See the [memory guide](https://platform.claude.com/docs/en/managed-agents/memory?sdk=http#view-and-edit-memories) to learn more about working with memories.

  - `type: "memory"`

  - `id: string`

    The unique ID of the memory (`mem_...`). It stays the same when the memory's path changes.

    To retrieve, update, or delete the memory, pass this ID.

  - `content_sha256: string`

    Lowercase hex SHA-256 digest of the UTF-8 `content` bytes (64 characters). The server applies no normalization, so clients can compute the same hash locally for staleness checks and as the value for a `content_sha256` precondition on update. Always populated, regardless of `view`.

  - `content_size_bytes: number`

    The size of the memory's `content` in UTF-8 bytes. It is set regardless of `view`.

    format: int32

  - `created_at: string`

    When this memory was created, in RFC 3339 format.

    format: date-time

  - `memory_store_id: string`

    ID of the memory store this memory belongs to (a `memstore_...` value).

  - `memory_version_id: string`

    The ID of the memory version that holds the memory's current content (`memver_...`).

    Memory versions don't have a flag that marks the latest one. Compare their IDs with this field instead.

    See the [memory guide](https://platform.claude.com/docs/en/managed-agents/memory?sdk=http#audit-memory-changes) to learn more about memory versions.

  - `path: string`

    Hierarchical path of the memory within the store, e.g. `/projects/foo/notes.md`. Always starts with `/`. Paths are case-sensitive and unique within a store. Maximum 1,024 bytes.

  - `updated_at: string`

    When the memory was last changed, in RFC 3339.

    To find out who made the change, look at `created_by` on the memory version that `memory_version_id` references.

    format: date-time

  - `content: optional string or null`

    The memory's UTF-8 text content, or `null` when the response uses `view=basic`.

    The maximum size is 100 kB (102,400 bytes).

### Example

```bash
curl https://api.anthropic.com/v1/memory_stores/$MEMORY_STORE_ID/memories/$MEMORY_ID \
    -H 'anthropic-version: 2026-10-21' \
    -H 'anthropic-beta: agent-memory-2026-07-22' \
    -H "Authorization: Bearer $ANTHROPIC_API_KEY"
```

#### Response (200)

```json
{
  "id": "id",
  "content_sha256": "content_sha256",
  "content_size_bytes": 0,
  "created_at": "2019-12-27T18:11:19.117Z",
  "memory_store_id": "memory_store_id",
  "memory_version_id": "memory_version_id",
  "path": "path",
  "type": "memory",
  "updated_at": "2019-12-27T18:11:19.117Z",
  "content": "content"
}
```

### Example (Claude Platform on AWS)

```bash
curl https://aws-external-anthropic.$AWS_REGION.api.aws/v1/memory_stores/$MEMORY_STORE_ID/memories/$MEMORY_ID \
    -H 'anthropic-version: 2026-10-21' \
    -H 'anthropic-beta: agent-memory-2026-07-22' \
    --aws-sigv4 "aws:amz:$AWS_REGION:aws-external-anthropic" \
    --user "$AWS_ACCESS_KEY_ID:$AWS_SECRET_ACCESS_KEY" \
    -H "x-amz-security-token: $AWS_SESSION_TOKEN" \
    -H "anthropic-workspace-id: $ANTHROPIC_AWS_WORKSPACE_ID"
```

### Example (Google Cloud, Anthropic managed)

```bash
curl https://claude.googleapis.com/v1/projects/$ANTHROPIC_GOOGLE_CLOUD_PROJECT/locations/global/workspaces/$ANTHROPIC_GOOGLE_CLOUD_WORKSPACE_ID/invoke/v1/memory_stores/$MEMORY_STORE_ID/memories/$MEMORY_ID \
    -H 'anthropic-version: 2026-10-21' \
    -H 'anthropic-beta: agent-memory-2026-07-22' \
    -H "Authorization: Bearer $(gcloud auth application-default print-access-token)"
```

## Update a Memory

**POST** `/v1/memory_stores/{memory_store_id}/memories/{memory_id}`

Update a Memory

### Path parameters

- `memory_store_id: string`

  The ID of the memory store that holds the memory (`memstore_...`).

- `memory_id: string`

  The ID of the memory to update (`mem_...`).

### Query parameters

- `view: optional BetaManagedAgentsMemoryView`

  Whether a `memory` or `memory_version` in the response includes its `content`. Defaults to `full` on retrieve operations and to `basic` on list, create, and update operations.

  With `full`, list operations return at most 20 items per page.

  - `"basic"`

    Return the object with `content` set to `null`. The `content_size_bytes` and `content_sha256` fields remain populated, so sync clients can diff without fetching content.

  - `"full"`

    Return the object with `content` populated. On list endpoints, `view=full` caps `limit` at 20.

### Headers

- `"anthropic-version": optional string`

  The version of the Claude API you want to use.

  Read more about versioning and our version history [here](https://platform.claude.com/docs/en/api/versioning?sdk=http).

- `"anthropic-beta": optional array of AnthropicBeta`

  This endpoint is in beta: requests must send `agent-memory-2026-07-22` or `managed-agents-2026-04-01` in this header.

  - `string`

  - `"computer-use-2024-10-22"`

  - `"computer-use-2025-01-24"`

  - `"output-128k-2025-02-19"`

  - `"mcp-client-2025-04-04"`

  - `"mcp-client-2025-11-20"`

  - `"dev-full-thinking-2025-05-14"`

  - `"interleaved-thinking-2025-05-14"`

  - `"code-execution-2025-05-22"`

  - `"context-1m-2025-08-07"`

  - `"context-management-2025-06-27"`

  - `"model-context-window-exceeded-2025-08-26"`

  - `"fast-mode-2026-02-01"`

  - `"output-300k-2026-03-24"`

  - `"user-profiles-2026-03-24"`

  - `"user-profiles-2026-08-18"`

  - `"user-profiles-2026-09-04"`

  - `"advisor-tool-2026-03-01"`

  - `"managed-agents-2026-04-01"`

  - `"dreaming-2026-04-21"`

  - `"thinking-token-count-2026-05-13"`

  - `"server-side-fallback-2026-06-01"`

  - `"server-side-fallback-2026-07-01"`

  - `"fallback-credit-2026-06-01"`

  - `"fallback-credit-2026-07-01"`

  - `"agent-memory-2026-07-22"`

  - `"mid-conversation-tool-changes-2026-07-01"`

  - `"compact-2026-01-12"`

  - `"computer-use-2025-11-24"`

  - `"mcp-tunnels-2026-06-22"`

  - `"structured-outputs-2025-11-13"`

  - `"task-budgets-2026-03-13"`

  - `"thinking-display-updates-2026-08-18"`

  - `"mid-conversation-output-config-2026-07-01"`

  - `"thinking-binding-controls-2026-08-01"`

  - `"mid-conversation-system-clear-at-2026-08-21"`

  - `"compact-2026-09-04"`

  - `"inline-tools-2026-09-15"`

  - `"mcp-client-2026-09-15"`

  - `"ce-plugins-2026-09-01"`

  - `"spend-limit-reads-2026-09-26"`

  - `"telemetry-destinations-2026-08-11"`

  - `"webhooks-2026-10-07"`

  - `"admin-user-sign-out-2026-10-08"`

  - `"message-threads-2026-08-12"`

  - `"analytics-usage-cost-2026-08-24"`

  - `"experimental-claude-tag-2026-10-21"`

  - `"admin-ip-allowlist-2026-10-22"`

  - `"ce-claude-code-managed-settings-2026-10-06"`

  - `"ce-connectors-2026-09-16"`

  - `"ce-project-tags-2026-10-09"`

  - `"efs-2026-10-01"`

  - `"google-managed-data-controls-2026-09-01"`

  - `"mcp-client-2026-11-21"`

  - `"platform-efs-attestation-2026-11-05"`

  - `"resumption-2026-10-08"`

  - `"thinking-display-titles-2026-12-01"`

  - `"user-profiles-billing-2026-10-01"`

- `"anthropic-workspace-id": optional string`

  Optional header to select the Workspace for this request. The value is a Workspace ID (for example, `wrkspc_011CZkZaBF1tNoB5wlCeusgy`).

  Only needed for credentials that can act on more than one Workspace. A credential that belongs to a specific Workspace may omit it; if sent, it must match that Workspace.

### Body parameters

- `content: optional string or null`

  New UTF-8 text content for the memory. Maximum 100 kB (102,400 bytes). Omit to leave the content unchanged (e.g., for a rename-only update).

- `path: optional string or null`

  The new path of the memory, which renames it. Omit it to keep the current path.

  The memory keeps its `id`. A path starts with `/` and has 1 to 20 segments. A segment can't be empty and can't be `.` or `..`. A path can't contain control characters, format characters, or the line and paragraph separators U+2028 and U+2029. It must be in Unicode Normalization Form C and at most 1,024 bytes long. Paths are case-sensitive.

  minLength: 2, maxLength: 1024, pattern: ^(/[^/ ]+)+$

- `precondition: optional BetaManagedAgentsPrecondition`

  The condition that the memory must meet for the update to apply. Omit it to update unconditionally.

  If the condition fails, the request fails with HTTP status 409.

  - `type: "content_sha256"`

  - `content_sha256: optional string`

    Expected `content_sha256` of the stored memory (64 lowercase hexadecimal characters). Typically the `content_sha256` returned by a prior read or list call. Because the server applies no content normalization, clients can also compute this locally as the SHA-256 of the UTF-8 content bytes.

    pattern: ^[a-f0-9]{64}$

### Returns

- `BetaManagedAgentsMemory object`

  A text document at a path inside a memory store.

  `content` is `null` when the response uses `view=basic`. `content_size_bytes` and `content_sha256` are always set, so you can detect changes without fetching the content. To retrieve, update, or delete a memory, pass its ID, which stays the same when its path changes.

  See the [memory guide](https://platform.claude.com/docs/en/managed-agents/memory?sdk=http#view-and-edit-memories) to learn more about working with memories.

  - `type: "memory"`

  - `id: string`

    The unique ID of the memory (`mem_...`). It stays the same when the memory's path changes.

    To retrieve, update, or delete the memory, pass this ID.

  - `content_sha256: string`

    Lowercase hex SHA-256 digest of the UTF-8 `content` bytes (64 characters). The server applies no normalization, so clients can compute the same hash locally for staleness checks and as the value for a `content_sha256` precondition on update. Always populated, regardless of `view`.

  - `content_size_bytes: number`

    The size of the memory's `content` in UTF-8 bytes. It is set regardless of `view`.

    format: int32

  - `created_at: string`

    When this memory was created, in RFC 3339 format.

    format: date-time

  - `memory_store_id: string`

    ID of the memory store this memory belongs to (a `memstore_...` value).

  - `memory_version_id: string`

    The ID of the memory version that holds the memory's current content (`memver_...`).

    Memory versions don't have a flag that marks the latest one. Compare their IDs with this field instead.

    See the [memory guide](https://platform.claude.com/docs/en/managed-agents/memory?sdk=http#audit-memory-changes) to learn more about memory versions.

  - `path: string`

    Hierarchical path of the memory within the store, e.g. `/projects/foo/notes.md`. Always starts with `/`. Paths are case-sensitive and unique within a store. Maximum 1,024 bytes.

  - `updated_at: string`

    When the memory was last changed, in RFC 3339.

    To find out who made the change, look at `created_by` on the memory version that `memory_version_id` references.

    format: date-time

  - `content: optional string or null`

    The memory's UTF-8 text content, or `null` when the response uses `view=basic`.

    The maximum size is 100 kB (102,400 bytes).

### Example

```bash
curl https://api.anthropic.com/v1/memory_stores/$MEMORY_STORE_ID/memories/$MEMORY_ID \
    -H 'Content-Type: application/json' \
    -H 'anthropic-version: 2026-10-21' \
    -H 'anthropic-beta: agent-memory-2026-07-22' \
    -H "Authorization: Bearer $ANTHROPIC_API_KEY" \
    -d '{}'
```

#### Response (200)

```json
{
  "id": "id",
  "content_sha256": "content_sha256",
  "content_size_bytes": 0,
  "created_at": "2019-12-27T18:11:19.117Z",
  "memory_store_id": "memory_store_id",
  "memory_version_id": "memory_version_id",
  "path": "path",
  "type": "memory",
  "updated_at": "2019-12-27T18:11:19.117Z",
  "content": "content"
}
```

### Example (Claude Platform on AWS)

```bash
curl https://aws-external-anthropic.$AWS_REGION.api.aws/v1/memory_stores/$MEMORY_STORE_ID/memories/$MEMORY_ID \
    -H 'Content-Type: application/json' \
    -H 'anthropic-version: 2026-10-21' \
    -H 'anthropic-beta: agent-memory-2026-07-22' \
    --aws-sigv4 "aws:amz:$AWS_REGION:aws-external-anthropic" \
    --user "$AWS_ACCESS_KEY_ID:$AWS_SECRET_ACCESS_KEY" \
    -H "x-amz-security-token: $AWS_SESSION_TOKEN" \
    -H "anthropic-workspace-id: $ANTHROPIC_AWS_WORKSPACE_ID" \
    -d '{}'
```

### Example (Google Cloud, Anthropic managed)

```bash
curl https://claude.googleapis.com/v1/projects/$ANTHROPIC_GOOGLE_CLOUD_PROJECT/locations/global/workspaces/$ANTHROPIC_GOOGLE_CLOUD_WORKSPACE_ID/invoke/v1/memory_stores/$MEMORY_STORE_ID/memories/$MEMORY_ID \
    -H 'Content-Type: application/json' \
    -H 'anthropic-version: 2026-10-21' \
    -H 'anthropic-beta: agent-memory-2026-07-22' \
    -H "Authorization: Bearer $(gcloud auth application-default print-access-token)" \
    -d '{}'
```

## Delete a Memory

**DELETE** `/v1/memory_stores/{memory_store_id}/memories/{memory_id}`

Delete a Memory

### Path parameters

- `memory_store_id: string`

  The ID of the memory store that holds the memory (`memstore_...`).

- `memory_id: string`

  The ID of the memory to delete (`mem_...`).

### Query parameters

- `expected_content_sha256: optional string`

  Delete the memory only if its current `content_sha256` equals this value, given as 64 lowercase hexadecimal characters. Omit it to delete unconditionally.

  If the hashes differ, the request fails with HTTP status 409 and nothing is deleted.

### Headers

- `"anthropic-version": optional string`

  The version of the Claude API you want to use.

  Read more about versioning and our version history [here](https://platform.claude.com/docs/en/api/versioning?sdk=http).

- `"anthropic-beta": optional array of AnthropicBeta`

  This endpoint is in beta: requests must send `agent-memory-2026-07-22` or `managed-agents-2026-04-01` in this header.

  - `string`

  - `"computer-use-2024-10-22"`

  - `"computer-use-2025-01-24"`

  - `"output-128k-2025-02-19"`

  - `"mcp-client-2025-04-04"`

  - `"mcp-client-2025-11-20"`

  - `"dev-full-thinking-2025-05-14"`

  - `"interleaved-thinking-2025-05-14"`

  - `"code-execution-2025-05-22"`

  - `"context-1m-2025-08-07"`

  - `"context-management-2025-06-27"`

  - `"model-context-window-exceeded-2025-08-26"`

  - `"fast-mode-2026-02-01"`

  - `"output-300k-2026-03-24"`

  - `"user-profiles-2026-03-24"`

  - `"user-profiles-2026-08-18"`

  - `"user-profiles-2026-09-04"`

  - `"advisor-tool-2026-03-01"`

  - `"managed-agents-2026-04-01"`

  - `"dreaming-2026-04-21"`

  - `"thinking-token-count-2026-05-13"`

  - `"server-side-fallback-2026-06-01"`

  - `"server-side-fallback-2026-07-01"`

  - `"fallback-credit-2026-06-01"`

  - `"fallback-credit-2026-07-01"`

  - `"agent-memory-2026-07-22"`

  - `"mid-conversation-tool-changes-2026-07-01"`

  - `"compact-2026-01-12"`

  - `"computer-use-2025-11-24"`

  - `"mcp-tunnels-2026-06-22"`

  - `"structured-outputs-2025-11-13"`

  - `"task-budgets-2026-03-13"`

  - `"thinking-display-updates-2026-08-18"`

  - `"mid-conversation-output-config-2026-07-01"`

  - `"thinking-binding-controls-2026-08-01"`

  - `"mid-conversation-system-clear-at-2026-08-21"`

  - `"compact-2026-09-04"`

  - `"inline-tools-2026-09-15"`

  - `"mcp-client-2026-09-15"`

  - `"ce-plugins-2026-09-01"`

  - `"spend-limit-reads-2026-09-26"`

  - `"telemetry-destinations-2026-08-11"`

  - `"webhooks-2026-10-07"`

  - `"admin-user-sign-out-2026-10-08"`

  - `"message-threads-2026-08-12"`

  - `"analytics-usage-cost-2026-08-24"`

  - `"experimental-claude-tag-2026-10-21"`

  - `"admin-ip-allowlist-2026-10-22"`

  - `"ce-claude-code-managed-settings-2026-10-06"`

  - `"ce-connectors-2026-09-16"`

  - `"ce-project-tags-2026-10-09"`

  - `"efs-2026-10-01"`

  - `"google-managed-data-controls-2026-09-01"`

  - `"mcp-client-2026-11-21"`

  - `"platform-efs-attestation-2026-11-05"`

  - `"resumption-2026-10-08"`

  - `"thinking-display-titles-2026-12-01"`

  - `"user-profiles-billing-2026-10-01"`

- `"anthropic-workspace-id": optional string`

  Optional header to select the Workspace for this request. The value is a Workspace ID (for example, `wrkspc_011CZkZaBF1tNoB5wlCeusgy`).

  Only needed for credentials that can act on more than one Workspace. A credential that belongs to a specific Workspace may omit it; if sent, it must match that Workspace.

### Returns

- `BetaManagedAgentsDeletedMemory object`

  The confirmation that [Delete a Memory](https://platform.claude.com/docs/en/api/beta/memory_stores/memories/delete?sdk=http) returns.

  Deleting a memory doesn't delete its versions. [List Memory Versions](https://platform.claude.com/docs/en/api/beta/memory_stores/memory_versions/list?sdk=http) returns them while they are retained: each version is kept for at least the version retention period after it was written, unless the store itself is deleted.

  See the [memory guide](https://platform.claude.com/docs/en/managed-agents/memory?sdk=http#audit-memory-changes) to learn more about how long versions are kept.

  - `type: "memory_deleted"`

  - `memory_id: string`

    ID of the deleted memory (a `mem_...` value).

  - `id: string`

    **Deprecated**: Use `memory_id` instead.

    ID of the deleted memory (a `mem_...` value).

### Example

```bash
curl https://api.anthropic.com/v1/memory_stores/$MEMORY_STORE_ID/memories/$MEMORY_ID \
    -X DELETE \
    -H 'anthropic-version: 2026-10-21' \
    -H 'anthropic-beta: agent-memory-2026-07-22' \
    -H "Authorization: Bearer $ANTHROPIC_API_KEY"
```

#### Response (200)

```json
{
  "id": "id",
  "memory_id": "memory_id",
  "type": "memory_deleted"
}
```

### Example (Claude Platform on AWS)

```bash
curl https://aws-external-anthropic.$AWS_REGION.api.aws/v1/memory_stores/$MEMORY_STORE_ID/memories/$MEMORY_ID \
    -X DELETE \
    -H 'anthropic-version: 2026-10-21' \
    -H 'anthropic-beta: agent-memory-2026-07-22' \
    --aws-sigv4 "aws:amz:$AWS_REGION:aws-external-anthropic" \
    --user "$AWS_ACCESS_KEY_ID:$AWS_SECRET_ACCESS_KEY" \
    -H "x-amz-security-token: $AWS_SESSION_TOKEN" \
    -H "anthropic-workspace-id: $ANTHROPIC_AWS_WORKSPACE_ID"
```

### Example (Google Cloud, Anthropic managed)

```bash
curl https://claude.googleapis.com/v1/projects/$ANTHROPIC_GOOGLE_CLOUD_PROJECT/locations/global/workspaces/$ANTHROPIC_GOOGLE_CLOUD_WORKSPACE_ID/invoke/v1/memory_stores/$MEMORY_STORE_ID/memories/$MEMORY_ID \
    -X DELETE \
    -H 'anthropic-version: 2026-10-21' \
    -H 'anthropic-beta: agent-memory-2026-07-22' \
    -H "Authorization: Bearer $(gcloud auth application-default print-access-token)"
```

## Domain types

### Beta Managed Agents Conflict Error Object

- `BetaManagedAgentsConflictErrorObject object`

  - `type: "conflict_error"`

  - `message: optional string`

### Beta Managed Agents Content SHA256 Precondition

- `BetaManagedAgentsContentSHA256Precondition object`

  A precondition that applies an update only if the memory's current content has the hash in `content_sha256`.

  If the hashes differ, the request fails with HTTP status 409. Retrieve the memory and retry. If the memory already has exactly the requested `content` and `path`, the request succeeds even though the hashes differ.

  - `type: "content_sha256"`

  - `content_sha256: optional string`

    Expected `content_sha256` of the stored memory (64 lowercase hexadecimal characters). Typically the `content_sha256` returned by a prior read or list call. Because the server applies no content normalization, clients can also compute this locally as the SHA-256 of the UTF-8 content bytes.

    pattern: ^[a-f0-9]{64}$

### Beta Managed Agents Deleted Memory

- `BetaManagedAgentsDeletedMemory object`

  The confirmation that [Delete a Memory](https://platform.claude.com/docs/en/api/beta/memory_stores/memories/delete?sdk=http) returns.

  Deleting a memory doesn't delete its versions. [List Memory Versions](https://platform.claude.com/docs/en/api/beta/memory_stores/memory_versions/list?sdk=http) returns them while they are retained: each version is kept for at least the version retention period after it was written, unless the store itself is deleted.

  See the [memory guide](https://platform.claude.com/docs/en/managed-agents/memory?sdk=http#audit-memory-changes) to learn more about how long versions are kept.

  - `type: "memory_deleted"`

  - `memory_id: string`

    ID of the deleted memory (a `mem_...` value).

  - `id: string`

    **Deprecated**: Use `memory_id` instead.

    ID of the deleted memory (a `mem_...` value).

### Beta Managed Agents Error Object

- `BetaManagedAgentsErrorObject = BetaInvalidRequestErrorObject or BetaAuthenticationErrorObject or BetaBillingErrorObject or 9 more`

  - `BetaInvalidRequestErrorObject object`

    - `type: "invalid_request_error"`

      The broad category of the error.

      default: invalid_request_error

    - `message: string`

      A human-readable explanation of the error. Its wording can change, so don't match on it.

      default: Invalid request

  - `BetaAuthenticationErrorObject object`

    - `type: "authentication_error"`

      The broad category of the error.

      default: authentication_error

    - `message: string`

      A human-readable explanation of the error. Its wording can change, so don't match on it.

      default: Authentication error

  - `BetaBillingErrorObject object`

    - `type: "billing_error"`

      The broad category of the error.

      default: billing_error

    - `message: string`

      A human-readable explanation of the error. Its wording can change, so don't match on it.

      default: Billing error

  - `BetaPermissionErrorObject object`

    - `type: "permission_error"`

      The broad category of the error.

      default: permission_error

    - `message: string`

      A human-readable explanation of the error. Its wording can change, so don't match on it.

      default: Permission denied

  - `BetaNotFoundErrorObject object`

    - `type: "not_found_error"`

      The broad category of the error.

      default: not_found_error

    - `message: string`

      A human-readable explanation of the error. Its wording can change, so don't match on it.

      default: Not found

  - `BetaRateLimitErrorObject object`

    - `type: "rate_limit_error"`

      The broad category of the error.

      default: rate_limit_error

    - `message: string`

      A human-readable explanation of the error. Its wording can change, so don't match on it.

      default: Rate limited

  - `BetaGatewayTimeoutErrorObject object`

    - `type: "timeout_error"`

      The broad category of the error.

      default: timeout_error

    - `message: string`

      A human-readable explanation of the error. Its wording can change, so don't match on it.

      default: Request timeout

  - `BetaAPIErrorObject object`

    - `type: "api_error"`

      The broad category of the error.

      default: api_error

    - `message: string`

      A human-readable explanation of the error. Its wording can change, so don't match on it.

      default: Internal server error

  - `BetaOverloadedErrorObject object`

    - `type: "overloaded_error"`

      The broad category of the error.

      default: overloaded_error

    - `message: string`

      A human-readable explanation of the error. Its wording can change, so don't match on it.

      default: Overloaded

  - `BetaManagedAgentsMemoryPreconditionFailedErrorObject object`

    The error returned with HTTP status 409 when a request's precondition doesn't hold for the memory's current state, such as `precondition` on an update or `expected_content_sha256` on a delete.

    The error doesn't include the memory's current state. Retrieve the memory to see its current content and `content_sha256` before you retry.

    See the [memory guide](https://platform.claude.com/docs/en/managed-agents/memory?sdk=http#safe-content-edits-optimistic-concurrency) to learn more about safe content edits with content hash preconditions.

    - `type: "memory_precondition_failed_error"`

    - `message: optional string`

  - `BetaManagedAgentsMemoryPathConflictErrorObject object`

    The error returned with HTTP status 409 when you create or rename a memory and the path you give is already used by another memory or overlaps another memory's path.

    Two paths overlap when one is an ancestor of the other, such as `/notes` and `/notes/todo.md`. To free the path, rename or delete the memory that `conflicting_memory_id` references, then retry. To change that memory instead of creating a new one, update it.

    To handle the error in code, use `conflicting_path` and `conflicting_memory_id` instead of `message`.

    - `type: "memory_path_conflict_error"`

    - `conflicting_memory_id: optional string`

      The ID of the memory that blocked the write (`mem_...`), or an empty string if that memory can't be identified.

      Retry the request when it is empty.

    - `conflicting_path: optional string`

      The path that blocked the write: the requested path, or the path of a memory that is an ancestor or descendant of it.

    - `message: optional string`

  - `BetaManagedAgentsConflictErrorObject object`

    - `type: "conflict_error"`

    - `message: optional string`

### Beta Managed Agents Memory

- `BetaManagedAgentsMemory object`

  A text document at a path inside a memory store.

  `content` is `null` when the response uses `view=basic`. `content_size_bytes` and `content_sha256` are always set, so you can detect changes without fetching the content. To retrieve, update, or delete a memory, pass its ID, which stays the same when its path changes.

  See the [memory guide](https://platform.claude.com/docs/en/managed-agents/memory?sdk=http#view-and-edit-memories) to learn more about working with memories.

  - `type: "memory"`

  - `id: string`

    The unique ID of the memory (`mem_...`). It stays the same when the memory's path changes.

    To retrieve, update, or delete the memory, pass this ID.

  - `content_sha256: string`

    Lowercase hex SHA-256 digest of the UTF-8 `content` bytes (64 characters). The server applies no normalization, so clients can compute the same hash locally for staleness checks and as the value for a `content_sha256` precondition on update. Always populated, regardless of `view`.

  - `content_size_bytes: number`

    The size of the memory's `content` in UTF-8 bytes. It is set regardless of `view`.

    format: int32

  - `created_at: string`

    When this memory was created, in RFC 3339 format.

    format: date-time

  - `memory_store_id: string`

    ID of the memory store this memory belongs to (a `memstore_...` value).

  - `memory_version_id: string`

    The ID of the memory version that holds the memory's current content (`memver_...`).

    Memory versions don't have a flag that marks the latest one. Compare their IDs with this field instead.

    See the [memory guide](https://platform.claude.com/docs/en/managed-agents/memory?sdk=http#audit-memory-changes) to learn more about memory versions.

  - `path: string`

    Hierarchical path of the memory within the store, e.g. `/projects/foo/notes.md`. Always starts with `/`. Paths are case-sensitive and unique within a store. Maximum 1,024 bytes.

  - `updated_at: string`

    When the memory was last changed, in RFC 3339.

    To find out who made the change, look at `created_by` on the memory version that `memory_version_id` references.

    format: date-time

  - `content: optional string or null`

    The memory's UTF-8 text content, or `null` when the response uses `view=basic`.

    The maximum size is 100 kB (102,400 bytes).

### Beta Managed Agents Memory List Item

- `BetaManagedAgentsMemoryListItem = BetaManagedAgentsMemory or BetaManagedAgentsMemoryPrefix`

  One item in a [List Memories](https://platform.claude.com/docs/en/api/beta/memory_stores/memories/list?sdk=http) response: a `memory`, or a `memory_prefix` marker when `depth` is `1`.

  - `BetaManagedAgentsMemory object`

    A text document at a path inside a memory store.

    `content` is `null` when the response uses `view=basic`. `content_size_bytes` and `content_sha256` are always set, so you can detect changes without fetching the content. To retrieve, update, or delete a memory, pass its ID, which stays the same when its path changes.

    See the [memory guide](https://platform.claude.com/docs/en/managed-agents/memory?sdk=http#view-and-edit-memories) to learn more about working with memories.

    - `type: "memory"`

    - `id: string`

      The unique ID of the memory (`mem_...`). It stays the same when the memory's path changes.

      To retrieve, update, or delete the memory, pass this ID.

    - `content_sha256: string`

      Lowercase hex SHA-256 digest of the UTF-8 `content` bytes (64 characters). The server applies no normalization, so clients can compute the same hash locally for staleness checks and as the value for a `content_sha256` precondition on update. Always populated, regardless of `view`.

    - `content_size_bytes: number`

      The size of the memory's `content` in UTF-8 bytes. It is set regardless of `view`.

      format: int32

    - `created_at: string`

      When this memory was created, in RFC 3339 format.

      format: date-time

    - `memory_store_id: string`

      ID of the memory store this memory belongs to (a `memstore_...` value).

    - `memory_version_id: string`

      The ID of the memory version that holds the memory's current content (`memver_...`).

      Memory versions don't have a flag that marks the latest one. Compare their IDs with this field instead.

      See the [memory guide](https://platform.claude.com/docs/en/managed-agents/memory?sdk=http#audit-memory-changes) to learn more about memory versions.

    - `path: string`

      Hierarchical path of the memory within the store, e.g. `/projects/foo/notes.md`. Always starts with `/`. Paths are case-sensitive and unique within a store. Maximum 1,024 bytes.

    - `updated_at: string`

      When the memory was last changed, in RFC 3339.

      To find out who made the change, look at `created_by` on the memory version that `memory_version_id` references.

      format: date-time

    - `content: optional string or null`

      The memory's UTF-8 text content, or `null` when the response uses `view=basic`.

      The maximum size is 100 kB (102,400 bytes).

  - `BetaManagedAgentsMemoryPrefix object`

    A directory marker that [List Memories](https://platform.claude.com/docs/en/api/beta/memory_stores/memories/list?sdk=http) returns instead of the memories below the requested `depth`.

    It stands for one or more memories whose paths start with `path`. It isn't a stored object and doesn't have an ID. Each marker counts toward the page `limit`.

    - `type: "memory_prefix"`

    - `path: string`

      The rolled-up path prefix, including a trailing `/` (e.g. `/projects/foo/`). Pass this value as `path_prefix` on a subsequent list call to drill into the directory.

### Beta Managed Agents Memory Path Conflict Error Object

- `BetaManagedAgentsMemoryPathConflictErrorObject object`

  The error returned with HTTP status 409 when you create or rename a memory and the path you give is already used by another memory or overlaps another memory's path.

  Two paths overlap when one is an ancestor of the other, such as `/notes` and `/notes/todo.md`. To free the path, rename or delete the memory that `conflicting_memory_id` references, then retry. To change that memory instead of creating a new one, update it.

  To handle the error in code, use `conflicting_path` and `conflicting_memory_id` instead of `message`.

  - `type: "memory_path_conflict_error"`

  - `conflicting_memory_id: optional string`

    The ID of the memory that blocked the write (`mem_...`), or an empty string if that memory can't be identified.

    Retry the request when it is empty.

  - `conflicting_path: optional string`

    The path that blocked the write: the requested path, or the path of a memory that is an ancestor or descendant of it.

  - `message: optional string`

### Beta Managed Agents Memory Precondition Failed Error Object

- `BetaManagedAgentsMemoryPreconditionFailedErrorObject object`

  The error returned with HTTP status 409 when a request's precondition doesn't hold for the memory's current state, such as `precondition` on an update or `expected_content_sha256` on a delete.

  The error doesn't include the memory's current state. Retrieve the memory to see its current content and `content_sha256` before you retry.

  See the [memory guide](https://platform.claude.com/docs/en/managed-agents/memory?sdk=http#safe-content-edits-optimistic-concurrency) to learn more about safe content edits with content hash preconditions.

  - `type: "memory_precondition_failed_error"`

  - `message: optional string`

### Beta Managed Agents Memory Prefix

- `BetaManagedAgentsMemoryPrefix object`

  A directory marker that [List Memories](https://platform.claude.com/docs/en/api/beta/memory_stores/memories/list?sdk=http) returns instead of the memories below the requested `depth`.

  It stands for one or more memories whose paths start with `path`. It isn't a stored object and doesn't have an ID. Each marker counts toward the page `limit`.

  - `type: "memory_prefix"`

  - `path: string`

    The rolled-up path prefix, including a trailing `/` (e.g. `/projects/foo/`). Pass this value as `path_prefix` on a subsequent list call to drill into the directory.

### Beta Managed Agents Memory View

- `BetaManagedAgentsMemoryView = "basic" or "full"`

  Whether a `memory` or `memory_version` in the response includes its `content`. Defaults to `full` on retrieve operations and to `basic` on list, create, and update operations.

  With `full`, list operations return at most 20 items per page.

  - `"basic"`

    Return the object with `content` set to `null`. The `content_size_bytes` and `content_sha256` fields remain populated, so sync clients can diff without fetching content.

  - `"full"`

    Return the object with `content` populated. On list endpoints, `view=full` caps `limit` at 20.

### Beta Managed Agents Precondition

- `BetaManagedAgentsPrecondition object`

  Optional condition that must hold for an update to apply. When omitted, the update is unconditional. Asserts the current state of the memory being updated. When an update changes `path`, the precondition still refers to the memory's current content, not the destination path. Currently the only supported variant is `content_sha256`.

  - `type: "content_sha256"`

  - `content_sha256: optional string`

    Expected `content_sha256` of the stored memory (64 lowercase hexadecimal characters). Typically the `content_sha256` returned by a prior read or list call. Because the server applies no content normalization, clients can also compute this locally as the SHA-256 of the UTF-8 content bytes.

    pattern: ^[a-f0-9]{64}$