---
title: Memory Stores (Amazon Bedrock)
url: https://platform.claude.com/docs/en/api/beta/bedrock/memory_stores
---

# Memory Stores (Amazon Bedrock)

To set up the client, see [Claude Managed Agents for Amazon Bedrock](https://platform.claude.com/docs/en/managed-agents/amazon-bedrock?sdk=http).

## Create a Memory Store

**POST** `/anthropic/v1/memory_stores`

Create a Memory Store

### Headers

- `"anthropic-version": optional string`

  The version of the Claude API you want to use.

  Read more about versioning and our version history [here](https://platform.claude.com/docs/en/api/versioning?sdk=http).

- `"anthropic-beta": optional array of AnthropicBeta`

  This endpoint is in beta: requests must send `managed-agents-2026-04-01` in this header.

  - `string`

  - `"computer-use-2024-10-22"`

  - `"computer-use-2025-01-24"`

  - `"output-128k-2025-02-19"`

  - `"mcp-client-2025-04-04"`

  - `"mcp-client-2025-11-20"`

  - `"dev-full-thinking-2025-05-14"`

  - `"interleaved-thinking-2025-05-14"`

  - `"code-execution-2025-05-22"`

  - `"context-1m-2025-08-07"`

  - `"context-management-2025-06-27"`

  - `"model-context-window-exceeded-2025-08-26"`

  - `"fast-mode-2026-02-01"`

  - `"output-300k-2026-03-24"`

  - `"user-profiles-2026-03-24"`

  - `"user-profiles-2026-08-18"`

  - `"user-profiles-2026-09-04"`

  - `"advisor-tool-2026-03-01"`

  - `"managed-agents-2026-04-01"`

  - `"dreaming-2026-04-21"`

  - `"thinking-token-count-2026-05-13"`

  - `"server-side-fallback-2026-06-01"`

  - `"server-side-fallback-2026-07-01"`

  - `"fallback-credit-2026-06-01"`

  - `"fallback-credit-2026-07-01"`

  - `"agent-memory-2026-07-22"`

  - `"mid-conversation-tool-changes-2026-07-01"`

  - `"compact-2026-01-12"`

  - `"computer-use-2025-11-24"`

  - `"mcp-tunnels-2026-06-22"`

  - `"structured-outputs-2025-11-13"`

  - `"task-budgets-2026-03-13"`

  - `"thinking-display-updates-2026-08-18"`

  - `"mid-conversation-output-config-2026-07-01"`

  - `"thinking-binding-controls-2026-08-01"`

  - `"mid-conversation-system-clear-at-2026-08-21"`

  - `"compact-2026-09-04"`

  - `"inline-tools-2026-09-15"`

  - `"mcp-client-2026-09-15"`

  - `"ce-plugins-2026-09-01"`

  - `"spend-limit-reads-2026-09-26"`

  - `"telemetry-destinations-2026-08-11"`

  - `"webhooks-2026-10-07"`

  - `"admin-user-sign-out-2026-10-08"`

  - `"message-threads-2026-08-12"`

  - `"analytics-usage-cost-2026-08-24"`

  - `"experimental-claude-tag-2026-10-21"`

  - `"admin-ip-allowlist-2026-10-22"`

  - `"ce-claude-code-managed-settings-2026-10-06"`

  - `"ce-connectors-2026-09-16"`

  - `"ce-project-tags-2026-10-09"`

  - `"efs-2026-10-01"`

  - `"google-managed-data-controls-2026-09-01"`

  - `"mcp-client-2026-11-21"`

  - `"platform-efs-attestation-2026-11-05"`

  - `"resumption-2026-10-08"`

  - `"thinking-display-titles-2026-12-01"`

  - `"user-profiles-billing-2026-10-01"`

### Body parameters

- `name: string`

  The name of the memory store, 1 to 255 characters long, without control characters. Names don't have to be unique. Shown to the agent in sessions that attach the store.

  minLength: 1, maxLength: 255

- `backend: optional BetaManagedAgentsMemoryStoreBackend or null`

  Where the store's memories are kept. Omitted and null mean `{"type": "managed"}`. Can't be changed after create.

  - `BetaManagedAgentsManagedMemoryStoreBackend object`

    The service manages the memories. You supply no S3 bucket, and nothing is mounted in the sandbox.

    - `type: "managed"`

- `description: optional string`

  Free-text description of what the store contains, up to 1,024 characters. Shown to the agent in sessions that attach the store, so word it to be useful to the agent.

  maxLength: 1024

- `metadata: optional map[string]`

  Key-value pairs for your own use. At most 16 pairs, keys up to 64 characters, values up to 512 characters.

### Returns

- `BetaManagedAgentsBedrockMemoryStore object`

  A `memory_store` on Amazon Bedrock: a named container for agent memories. Attach a store to a session via `resources[]`.

  - `type: "memory_store"`

  - `id: string`

    The unique ID of the memory store (`memstore_...`). Use it to attach the store to a session.

    pattern: ^memstore_(local_)?[0-9A-Za-z]{24}$

  - `archived_at: string or null`

    When the memory store was archived. Null if it hasn't been.

    format: date-time

  - `backend: BetaManagedAgentsMemoryStoreBackend`

    Where the store's memories are kept. It never changes.

    - `BetaManagedAgentsManagedMemoryStoreBackend object`

      The service manages the memories. You supply no S3 bucket, and nothing is mounted in the sandbox.

      - `type: "managed"`

  - `created_at: string`

    When the memory store was created.

    format: date-time

  - `created_by: BetaManagedAgentsCallerIdentity or null`

    The caller that created the memory store. Null when no creator was recorded.

    - `BetaManagedAgentsPersonActor object`

      A person who signed in through an identity provider.

      - `type: "person_actor"`

      - `issuer: string`

        The person's identity provider.

        maxLength: 512

      - `subject: string`

        The person's subject at that identity provider.

        maxLength: 1024

    - `BetaManagedAgentsRoleActor object`

      An IAM role.

      - `type: "role_actor"`

      - `arn: string`

        The IAM role's ARN.

        maxLength: 768

      - `role_id: string`

        The IAM role's unique ID.

        maxLength: 128

    - `BetaManagedAgentsIAMUserActor object`

      An IAM user.

      - `type: "iam_user_actor"`

      - `arn: string`

        The IAM user's ARN at the time of the request. Renaming the user changes its ARN and not its ID.

        maxLength: 768

      - `iam_user_id: string`

        The IAM user's unique ID.

        maxLength: 128

    - `BetaManagedAgentsRootUserActor object`

      The root user of an AWS account.

      - `type: "root_user_actor"`

      - `arn: string`

        The root user's ARN.

        maxLength: 768

  - `description: string`

    Free-text description of what the store contains. Empty string when unset.

  - `metadata: map[string]`

    Key-value pairs for your own use.

  - `name: string`

    Human-readable name for the store.

  - `resource_arn: string or null`

    ARN of the memory store itself, not of an IAM role. It never changes. Null for a store that was created without one.

    maxLength: 512

  - `updated_at: string`

    When the memory store was last changed. Archiving the store sets it too, the first time only.

    format: date-time

### Example

```bash
curl https://bedrock.$AWS_REGION.amazonaws.com/anthropic/v1/memory_stores \
    -H 'Content-Type: application/json' \
    -H 'anthropic-version: 2026-10-21' \
    -H 'anthropic-beta: managed-agents-2026-04-01' \
    --aws-sigv4 "aws:amz:$AWS_REGION:bedrock" \
    --user "$AWS_ACCESS_KEY_ID:$AWS_SECRET_ACCESS_KEY" \
    -H "x-amz-security-token: $AWS_SESSION_TOKEN" \
    -d '{
          "name": "User Preferences",
          "description": "Per-user preferences and project context."
        }'
```

#### Response (200)

```json
{
  "id": "memstore_01Wf3kQ8tZxB2mVr7HcJ4aNd",
  "archived_at": null,
  "backend": {
    "type": "managed"
  },
  "created_at": "2026-03-15T10:00:00Z",
  "created_by": {
    "arn": "arn:aws:iam::111122223333:role/ExampleRole",
    "role_id": "AROAEXAMPLEID",
    "type": "role_actor"
  },
  "description": "Per-user preferences and project context.",
  "metadata": {},
  "name": "User Preferences",
  "resource_arn": null,
  "type": "memory_store",
  "updated_at": "2026-03-15T10:00:00Z"
}
```

## List Memory Stores

**GET** `/anthropic/v1/memory_stores`

List Memory Stores

### Query parameters

- `"created_at[gte]": optional string`

  Return only memory stores created at or after this time (inclusive).

  format: date-time

- `"created_at[lte]": optional string`

  Return only memory stores created at or before this time.

  format: date-time

- `created_by_me: optional boolean`

  When true, returns only memory stores that the caller created. Default: false.

- `include_archived: optional boolean`

  Include archived stores in results. Defaults to false.

- `limit: optional number`

  Maximum number of stores to return per page. Default 20, maximum 100.

  format: int32, maximum: 100

- `page: optional string`

  Opaque pagination cursor from a previous response. It doesn't carry filters: resend them with every request.

### Headers

- `"anthropic-version": optional string`

  The version of the Claude API you want to use.

  Read more about versioning and our version history [here](https://platform.claude.com/docs/en/api/versioning?sdk=http).

- `"anthropic-beta": optional array of AnthropicBeta`

  This endpoint is in beta: requests must send `managed-agents-2026-04-01` in this header.

  - `string`

  - `"computer-use-2024-10-22"`

  - `"computer-use-2025-01-24"`

  - `"output-128k-2025-02-19"`

  - `"mcp-client-2025-04-04"`

  - `"mcp-client-2025-11-20"`

  - `"dev-full-thinking-2025-05-14"`

  - `"interleaved-thinking-2025-05-14"`

  - `"code-execution-2025-05-22"`

  - `"context-1m-2025-08-07"`

  - `"context-management-2025-06-27"`

  - `"model-context-window-exceeded-2025-08-26"`

  - `"fast-mode-2026-02-01"`

  - `"output-300k-2026-03-24"`

  - `"user-profiles-2026-03-24"`

  - `"user-profiles-2026-08-18"`

  - `"user-profiles-2026-09-04"`

  - `"advisor-tool-2026-03-01"`

  - `"managed-agents-2026-04-01"`

  - `"dreaming-2026-04-21"`

  - `"thinking-token-count-2026-05-13"`

  - `"server-side-fallback-2026-06-01"`

  - `"server-side-fallback-2026-07-01"`

  - `"fallback-credit-2026-06-01"`

  - `"fallback-credit-2026-07-01"`

  - `"agent-memory-2026-07-22"`

  - `"mid-conversation-tool-changes-2026-07-01"`

  - `"compact-2026-01-12"`

  - `"computer-use-2025-11-24"`

  - `"mcp-tunnels-2026-06-22"`

  - `"structured-outputs-2025-11-13"`

  - `"task-budgets-2026-03-13"`

  - `"thinking-display-updates-2026-08-18"`

  - `"mid-conversation-output-config-2026-07-01"`

  - `"thinking-binding-controls-2026-08-01"`

  - `"mid-conversation-system-clear-at-2026-08-21"`

  - `"compact-2026-09-04"`

  - `"inline-tools-2026-09-15"`

  - `"mcp-client-2026-09-15"`

  - `"ce-plugins-2026-09-01"`

  - `"spend-limit-reads-2026-09-26"`

  - `"telemetry-destinations-2026-08-11"`

  - `"webhooks-2026-10-07"`

  - `"admin-user-sign-out-2026-10-08"`

  - `"message-threads-2026-08-12"`

  - `"analytics-usage-cost-2026-08-24"`

  - `"experimental-claude-tag-2026-10-21"`

  - `"admin-ip-allowlist-2026-10-22"`

  - `"ce-claude-code-managed-settings-2026-10-06"`

  - `"ce-connectors-2026-09-16"`

  - `"ce-project-tags-2026-10-09"`

  - `"efs-2026-10-01"`

  - `"google-managed-data-controls-2026-09-01"`

  - `"mcp-client-2026-11-21"`

  - `"platform-efs-attestation-2026-11-05"`

  - `"resumption-2026-10-08"`

  - `"thinking-display-titles-2026-12-01"`

  - `"user-profiles-billing-2026-10-01"`

### Returns

- `data: array of BetaManagedAgentsBedrockMemoryStoreListItem`

  Memory stores on this page, newest first.

  - `type: "memory_store"`

  - `id: string`

    The unique ID of the memory store (`memstore_...`). Use it to attach the store to a session.

    pattern: ^memstore_(local_)?[0-9A-Za-z]{24}$

  - `archived_at: string or null`

    When the memory store was archived. Null if it hasn't been.

    format: date-time

  - `created_at: string`

    When the memory store was created.

    format: date-time

  - `created_by_me: boolean`

    True when the caller that made this list request created the memory store. Otherwise false.

  - `name: string`

    Human-readable name for the store.

  - `resource_arn: string or null`

    ARN of the memory store itself, not of an IAM role. It never changes. Null for a store that was created without one.

    maxLength: 512

  - `updated_at: string`

    When the memory store was last changed. Archiving the store sets it too, the first time only.

    format: date-time

- `next_page: string or null`

  Opaque cursor for the next page, or `null` if there are no more results.

  pattern: ^page_[A-Za-z0-9_-]+$

### Example

```bash
curl https://bedrock.$AWS_REGION.amazonaws.com/anthropic/v1/memory_stores \
    -H 'anthropic-version: 2026-10-21' \
    -H 'anthropic-beta: managed-agents-2026-04-01' \
    --aws-sigv4 "aws:amz:$AWS_REGION:bedrock" \
    --user "$AWS_ACCESS_KEY_ID:$AWS_SECRET_ACCESS_KEY" \
    -H "x-amz-security-token: $AWS_SESSION_TOKEN"
```

#### Response (200)

```json
{
  "data": [
    {
      "id": "memstore_01Wf3kQ8tZxB2mVr7HcJ4aNd",
      "archived_at": null,
      "created_at": "2026-03-15T10:00:00Z",
      "created_by_me": true,
      "name": "User Preferences",
      "resource_arn": null,
      "type": "memory_store",
      "updated_at": "2026-03-15T10:00:00Z"
    }
  ],
  "next_page": "page_N"
}
```

## Retrieve a Memory Store

**GET** `/anthropic/v1/memory_stores/{memory_store_id}`

Retrieve a Memory Store

### Path parameters

- `memory_store_id: string`

  The ID of the memory store to retrieve (`memstore_...`).

### Headers

- `"anthropic-version": optional string`

  The version of the Claude API you want to use.

  Read more about versioning and our version history [here](https://platform.claude.com/docs/en/api/versioning?sdk=http).

- `"anthropic-beta": optional array of AnthropicBeta`

  This endpoint is in beta: requests must send `managed-agents-2026-04-01` in this header.

  - `string`

  - `"computer-use-2024-10-22"`

  - `"computer-use-2025-01-24"`

  - `"output-128k-2025-02-19"`

  - `"mcp-client-2025-04-04"`

  - `"mcp-client-2025-11-20"`

  - `"dev-full-thinking-2025-05-14"`

  - `"interleaved-thinking-2025-05-14"`

  - `"code-execution-2025-05-22"`

  - `"context-1m-2025-08-07"`

  - `"context-management-2025-06-27"`

  - `"model-context-window-exceeded-2025-08-26"`

  - `"fast-mode-2026-02-01"`

  - `"output-300k-2026-03-24"`

  - `"user-profiles-2026-03-24"`

  - `"user-profiles-2026-08-18"`

  - `"user-profiles-2026-09-04"`

  - `"advisor-tool-2026-03-01"`

  - `"managed-agents-2026-04-01"`

  - `"dreaming-2026-04-21"`

  - `"thinking-token-count-2026-05-13"`

  - `"server-side-fallback-2026-06-01"`

  - `"server-side-fallback-2026-07-01"`

  - `"fallback-credit-2026-06-01"`

  - `"fallback-credit-2026-07-01"`

  - `"agent-memory-2026-07-22"`

  - `"mid-conversation-tool-changes-2026-07-01"`

  - `"compact-2026-01-12"`

  - `"computer-use-2025-11-24"`

  - `"mcp-tunnels-2026-06-22"`

  - `"structured-outputs-2025-11-13"`

  - `"task-budgets-2026-03-13"`

  - `"thinking-display-updates-2026-08-18"`

  - `"mid-conversation-output-config-2026-07-01"`

  - `"thinking-binding-controls-2026-08-01"`

  - `"mid-conversation-system-clear-at-2026-08-21"`

  - `"compact-2026-09-04"`

  - `"inline-tools-2026-09-15"`

  - `"mcp-client-2026-09-15"`

  - `"ce-plugins-2026-09-01"`

  - `"spend-limit-reads-2026-09-26"`

  - `"telemetry-destinations-2026-08-11"`

  - `"webhooks-2026-10-07"`

  - `"admin-user-sign-out-2026-10-08"`

  - `"message-threads-2026-08-12"`

  - `"analytics-usage-cost-2026-08-24"`

  - `"experimental-claude-tag-2026-10-21"`

  - `"admin-ip-allowlist-2026-10-22"`

  - `"ce-claude-code-managed-settings-2026-10-06"`

  - `"ce-connectors-2026-09-16"`

  - `"ce-project-tags-2026-10-09"`

  - `"efs-2026-10-01"`

  - `"google-managed-data-controls-2026-09-01"`

  - `"mcp-client-2026-11-21"`

  - `"platform-efs-attestation-2026-11-05"`

  - `"resumption-2026-10-08"`

  - `"thinking-display-titles-2026-12-01"`

  - `"user-profiles-billing-2026-10-01"`

### Returns

- `BetaManagedAgentsBedrockMemoryStore object`

  A `memory_store` on Amazon Bedrock: a named container for agent memories. Attach a store to a session via `resources[]`.

  - `type: "memory_store"`

  - `id: string`

    The unique ID of the memory store (`memstore_...`). Use it to attach the store to a session.

    pattern: ^memstore_(local_)?[0-9A-Za-z]{24}$

  - `archived_at: string or null`

    When the memory store was archived. Null if it hasn't been.

    format: date-time

  - `backend: BetaManagedAgentsMemoryStoreBackend`

    Where the store's memories are kept. It never changes.

    - `BetaManagedAgentsManagedMemoryStoreBackend object`

      The service manages the memories. You supply no S3 bucket, and nothing is mounted in the sandbox.

      - `type: "managed"`

  - `created_at: string`

    When the memory store was created.

    format: date-time

  - `created_by: BetaManagedAgentsCallerIdentity or null`

    The caller that created the memory store. Null when no creator was recorded.

    - `BetaManagedAgentsPersonActor object`

      A person who signed in through an identity provider.

      - `type: "person_actor"`

      - `issuer: string`

        The person's identity provider.

        maxLength: 512

      - `subject: string`

        The person's subject at that identity provider.

        maxLength: 1024

    - `BetaManagedAgentsRoleActor object`

      An IAM role.

      - `type: "role_actor"`

      - `arn: string`

        The IAM role's ARN.

        maxLength: 768

      - `role_id: string`

        The IAM role's unique ID.

        maxLength: 128

    - `BetaManagedAgentsIAMUserActor object`

      An IAM user.

      - `type: "iam_user_actor"`

      - `arn: string`

        The IAM user's ARN at the time of the request. Renaming the user changes its ARN and not its ID.

        maxLength: 768

      - `iam_user_id: string`

        The IAM user's unique ID.

        maxLength: 128

    - `BetaManagedAgentsRootUserActor object`

      The root user of an AWS account.

      - `type: "root_user_actor"`

      - `arn: string`

        The root user's ARN.

        maxLength: 768

  - `description: string`

    Free-text description of what the store contains. Empty string when unset.

  - `metadata: map[string]`

    Key-value pairs for your own use.

  - `name: string`

    Human-readable name for the store.

  - `resource_arn: string or null`

    ARN of the memory store itself, not of an IAM role. It never changes. Null for a store that was created without one.

    maxLength: 512

  - `updated_at: string`

    When the memory store was last changed. Archiving the store sets it too, the first time only.

    format: date-time

### Example

```bash
curl https://bedrock.$AWS_REGION.amazonaws.com/anthropic/v1/memory_stores/$MEMORY_STORE_ID \
    -H 'anthropic-version: 2026-10-21' \
    -H 'anthropic-beta: managed-agents-2026-04-01' \
    --aws-sigv4 "aws:amz:$AWS_REGION:bedrock" \
    --user "$AWS_ACCESS_KEY_ID:$AWS_SECRET_ACCESS_KEY" \
    -H "x-amz-security-token: $AWS_SESSION_TOKEN"
```

#### Response (200)

```json
{
  "id": "memstore_01Wf3kQ8tZxB2mVr7HcJ4aNd",
  "archived_at": null,
  "backend": {
    "type": "managed"
  },
  "created_at": "2026-03-15T10:00:00Z",
  "created_by": {
    "arn": "arn:aws:iam::111122223333:role/ExampleRole",
    "role_id": "AROAEXAMPLEID",
    "type": "role_actor"
  },
  "description": "Per-user preferences and project context.",
  "metadata": {},
  "name": "User Preferences",
  "resource_arn": null,
  "type": "memory_store",
  "updated_at": "2026-03-15T10:00:00Z"
}
```

## Update a Memory Store

**POST** `/anthropic/v1/memory_stores/{memory_store_id}`

Update a Memory Store

### Path parameters

- `memory_store_id: string`

  The ID of the memory store to update (`memstore_...`). The request fails with HTTP status 400 if the store is archived.

### Headers

- `"anthropic-version": optional string`

  The version of the Claude API you want to use.

  Read more about versioning and our version history [here](https://platform.claude.com/docs/en/api/versioning?sdk=http).

- `"anthropic-beta": optional array of AnthropicBeta`

  This endpoint is in beta: requests must send `managed-agents-2026-04-01` in this header.

  - `string`

  - `"computer-use-2024-10-22"`

  - `"computer-use-2025-01-24"`

  - `"output-128k-2025-02-19"`

  - `"mcp-client-2025-04-04"`

  - `"mcp-client-2025-11-20"`

  - `"dev-full-thinking-2025-05-14"`

  - `"interleaved-thinking-2025-05-14"`

  - `"code-execution-2025-05-22"`

  - `"context-1m-2025-08-07"`

  - `"context-management-2025-06-27"`

  - `"model-context-window-exceeded-2025-08-26"`

  - `"fast-mode-2026-02-01"`

  - `"output-300k-2026-03-24"`

  - `"user-profiles-2026-03-24"`

  - `"user-profiles-2026-08-18"`

  - `"user-profiles-2026-09-04"`

  - `"advisor-tool-2026-03-01"`

  - `"managed-agents-2026-04-01"`

  - `"dreaming-2026-04-21"`

  - `"thinking-token-count-2026-05-13"`

  - `"server-side-fallback-2026-06-01"`

  - `"server-side-fallback-2026-07-01"`

  - `"fallback-credit-2026-06-01"`

  - `"fallback-credit-2026-07-01"`

  - `"agent-memory-2026-07-22"`

  - `"mid-conversation-tool-changes-2026-07-01"`

  - `"compact-2026-01-12"`

  - `"computer-use-2025-11-24"`

  - `"mcp-tunnels-2026-06-22"`

  - `"structured-outputs-2025-11-13"`

  - `"task-budgets-2026-03-13"`

  - `"thinking-display-updates-2026-08-18"`

  - `"mid-conversation-output-config-2026-07-01"`

  - `"thinking-binding-controls-2026-08-01"`

  - `"mid-conversation-system-clear-at-2026-08-21"`

  - `"compact-2026-09-04"`

  - `"inline-tools-2026-09-15"`

  - `"mcp-client-2026-09-15"`

  - `"ce-plugins-2026-09-01"`

  - `"spend-limit-reads-2026-09-26"`

  - `"telemetry-destinations-2026-08-11"`

  - `"webhooks-2026-10-07"`

  - `"admin-user-sign-out-2026-10-08"`

  - `"message-threads-2026-08-12"`

  - `"analytics-usage-cost-2026-08-24"`

  - `"experimental-claude-tag-2026-10-21"`

  - `"admin-ip-allowlist-2026-10-22"`

  - `"ce-claude-code-managed-settings-2026-10-06"`

  - `"ce-connectors-2026-09-16"`

  - `"ce-project-tags-2026-10-09"`

  - `"efs-2026-10-01"`

  - `"google-managed-data-controls-2026-09-01"`

  - `"mcp-client-2026-11-21"`

  - `"platform-efs-attestation-2026-11-05"`

  - `"resumption-2026-10-08"`

  - `"thinking-display-titles-2026-12-01"`

  - `"user-profiles-billing-2026-10-01"`

### Body parameters

- `description: optional string or null`

  New description for the store, up to 1,024 characters. Pass an empty string to clear it.

  maxLength: 1024

- `metadata: optional map[string] or null`

  Changes to apply to the memory store's metadata. Keys you leave out keep their values.

  Set a key to a string to add or replace it, or to `null` to remove it. After the change, the metadata can hold at most 16 key-value pairs. Keys are 1 to 64 characters long and values at most 512 characters.

- `name: optional string or null`

  The new name of the memory store, 1 to 255 characters long, without control characters.

  Sessions created after the change use the new name for the store's directory under `/mnt/memory/`.

  minLength: 1, maxLength: 255

### Returns

- `BetaManagedAgentsBedrockMemoryStore object`

  A `memory_store` on Amazon Bedrock: a named container for agent memories. Attach a store to a session via `resources[]`.

  - `type: "memory_store"`

  - `id: string`

    The unique ID of the memory store (`memstore_...`). Use it to attach the store to a session.

    pattern: ^memstore_(local_)?[0-9A-Za-z]{24}$

  - `archived_at: string or null`

    When the memory store was archived. Null if it hasn't been.

    format: date-time

  - `backend: BetaManagedAgentsMemoryStoreBackend`

    Where the store's memories are kept. It never changes.

    - `BetaManagedAgentsManagedMemoryStoreBackend object`

      The service manages the memories. You supply no S3 bucket, and nothing is mounted in the sandbox.

      - `type: "managed"`

  - `created_at: string`

    When the memory store was created.

    format: date-time

  - `created_by: BetaManagedAgentsCallerIdentity or null`

    The caller that created the memory store. Null when no creator was recorded.

    - `BetaManagedAgentsPersonActor object`

      A person who signed in through an identity provider.

      - `type: "person_actor"`

      - `issuer: string`

        The person's identity provider.

        maxLength: 512

      - `subject: string`

        The person's subject at that identity provider.

        maxLength: 1024

    - `BetaManagedAgentsRoleActor object`

      An IAM role.

      - `type: "role_actor"`

      - `arn: string`

        The IAM role's ARN.

        maxLength: 768

      - `role_id: string`

        The IAM role's unique ID.

        maxLength: 128

    - `BetaManagedAgentsIAMUserActor object`

      An IAM user.

      - `type: "iam_user_actor"`

      - `arn: string`

        The IAM user's ARN at the time of the request. Renaming the user changes its ARN and not its ID.

        maxLength: 768

      - `iam_user_id: string`

        The IAM user's unique ID.

        maxLength: 128

    - `BetaManagedAgentsRootUserActor object`

      The root user of an AWS account.

      - `type: "root_user_actor"`

      - `arn: string`

        The root user's ARN.

        maxLength: 768

  - `description: string`

    Free-text description of what the store contains. Empty string when unset.

  - `metadata: map[string]`

    Key-value pairs for your own use.

  - `name: string`

    Human-readable name for the store.

  - `resource_arn: string or null`

    ARN of the memory store itself, not of an IAM role. It never changes. Null for a store that was created without one.

    maxLength: 512

  - `updated_at: string`

    When the memory store was last changed. Archiving the store sets it too, the first time only.

    format: date-time

### Example

```bash
curl https://bedrock.$AWS_REGION.amazonaws.com/anthropic/v1/memory_stores/$MEMORY_STORE_ID \
    -H 'Content-Type: application/json' \
    -H 'anthropic-version: 2026-10-21' \
    -H 'anthropic-beta: managed-agents-2026-04-01' \
    --aws-sigv4 "aws:amz:$AWS_REGION:bedrock" \
    --user "$AWS_ACCESS_KEY_ID:$AWS_SECRET_ACCESS_KEY" \
    -H "x-amz-security-token: $AWS_SESSION_TOKEN" \
    -d '{}'
```

#### Response (200)

```json
{
  "id": "memstore_01Wf3kQ8tZxB2mVr7HcJ4aNd",
  "archived_at": null,
  "backend": {
    "type": "managed"
  },
  "created_at": "2026-03-15T10:00:00Z",
  "created_by": {
    "arn": "arn:aws:iam::111122223333:role/ExampleRole",
    "role_id": "AROAEXAMPLEID",
    "type": "role_actor"
  },
  "description": "Per-user preferences and project context.",
  "metadata": {},
  "name": "User Preferences",
  "resource_arn": null,
  "type": "memory_store",
  "updated_at": "2026-03-15T10:00:00Z"
}
```

## Delete a Memory Store

**DELETE** `/anthropic/v1/memory_stores/{memory_store_id}`

Delete a Memory Store

### Path parameters

- `memory_store_id: string`

  The ID of the memory store to delete (`memstore_...`). Deleting a store can't be undone, and no other store can take its ID.

### Headers

- `"anthropic-version": optional string`

  The version of the Claude API you want to use.

  Read more about versioning and our version history [here](https://platform.claude.com/docs/en/api/versioning?sdk=http).

- `"anthropic-beta": optional array of AnthropicBeta`

  This endpoint is in beta: requests must send `managed-agents-2026-04-01` in this header.

  - `string`

  - `"computer-use-2024-10-22"`

  - `"computer-use-2025-01-24"`

  - `"output-128k-2025-02-19"`

  - `"mcp-client-2025-04-04"`

  - `"mcp-client-2025-11-20"`

  - `"dev-full-thinking-2025-05-14"`

  - `"interleaved-thinking-2025-05-14"`

  - `"code-execution-2025-05-22"`

  - `"context-1m-2025-08-07"`

  - `"context-management-2025-06-27"`

  - `"model-context-window-exceeded-2025-08-26"`

  - `"fast-mode-2026-02-01"`

  - `"output-300k-2026-03-24"`

  - `"user-profiles-2026-03-24"`

  - `"user-profiles-2026-08-18"`

  - `"user-profiles-2026-09-04"`

  - `"advisor-tool-2026-03-01"`

  - `"managed-agents-2026-04-01"`

  - `"dreaming-2026-04-21"`

  - `"thinking-token-count-2026-05-13"`

  - `"server-side-fallback-2026-06-01"`

  - `"server-side-fallback-2026-07-01"`

  - `"fallback-credit-2026-06-01"`

  - `"fallback-credit-2026-07-01"`

  - `"agent-memory-2026-07-22"`

  - `"mid-conversation-tool-changes-2026-07-01"`

  - `"compact-2026-01-12"`

  - `"computer-use-2025-11-24"`

  - `"mcp-tunnels-2026-06-22"`

  - `"structured-outputs-2025-11-13"`

  - `"task-budgets-2026-03-13"`

  - `"thinking-display-updates-2026-08-18"`

  - `"mid-conversation-output-config-2026-07-01"`

  - `"thinking-binding-controls-2026-08-01"`

  - `"mid-conversation-system-clear-at-2026-08-21"`

  - `"compact-2026-09-04"`

  - `"inline-tools-2026-09-15"`

  - `"mcp-client-2026-09-15"`

  - `"ce-plugins-2026-09-01"`

  - `"spend-limit-reads-2026-09-26"`

  - `"telemetry-destinations-2026-08-11"`

  - `"webhooks-2026-10-07"`

  - `"admin-user-sign-out-2026-10-08"`

  - `"message-threads-2026-08-12"`

  - `"analytics-usage-cost-2026-08-24"`

  - `"experimental-claude-tag-2026-10-21"`

  - `"admin-ip-allowlist-2026-10-22"`

  - `"ce-claude-code-managed-settings-2026-10-06"`

  - `"ce-connectors-2026-09-16"`

  - `"ce-project-tags-2026-10-09"`

  - `"efs-2026-10-01"`

  - `"google-managed-data-controls-2026-09-01"`

  - `"mcp-client-2026-11-21"`

  - `"platform-efs-attestation-2026-11-05"`

  - `"resumption-2026-10-08"`

  - `"thinking-display-titles-2026-12-01"`

  - `"user-profiles-billing-2026-10-01"`

### Returns

- `BetaManagedAgentsDeletedMemoryStore object`

  Confirmation that a `memory_store` was deleted.

  - `type: "memory_store_deleted"`

  - `memory_store_id: string`

    ID of the deleted memory store (a `memstore_...` identifier). The store and all its memories and versions are no longer retrievable.

  - `id: string`

    **Deprecated**: Use `memory_store_id` instead.

    ID of the deleted memory store (a `memstore_...` identifier). The store and all its memories and versions are no longer retrievable.

### Example

```bash
curl https://bedrock.$AWS_REGION.amazonaws.com/anthropic/v1/memory_stores/$MEMORY_STORE_ID \
    -X DELETE \
    -H 'anthropic-version: 2026-10-21' \
    -H 'anthropic-beta: managed-agents-2026-04-01' \
    --aws-sigv4 "aws:amz:$AWS_REGION:bedrock" \
    --user "$AWS_ACCESS_KEY_ID:$AWS_SECRET_ACCESS_KEY" \
    -H "x-amz-security-token: $AWS_SESSION_TOKEN"
```

#### Response (200)

```json
{
  "id": "id",
  "memory_store_id": "memory_store_id",
  "type": "memory_store_deleted"
}
```

## Archive a Memory Store

**POST** `/anthropic/v1/memory_stores/{memory_store_id}/archive`

Archive a Memory Store

### Path parameters

- `memory_store_id: string`

  The ID of the memory store to archive (`memstore_...`). Archiving can't be undone. Archiving a store that is already archived returns it unchanged.

### Headers

- `"anthropic-version": optional string`

  The version of the Claude API you want to use.

  Read more about versioning and our version history [here](https://platform.claude.com/docs/en/api/versioning?sdk=http).

- `"anthropic-beta": optional array of AnthropicBeta`

  This endpoint is in beta: requests must send `managed-agents-2026-04-01` in this header.

  - `string`

  - `"computer-use-2024-10-22"`

  - `"computer-use-2025-01-24"`

  - `"output-128k-2025-02-19"`

  - `"mcp-client-2025-04-04"`

  - `"mcp-client-2025-11-20"`

  - `"dev-full-thinking-2025-05-14"`

  - `"interleaved-thinking-2025-05-14"`

  - `"code-execution-2025-05-22"`

  - `"context-1m-2025-08-07"`

  - `"context-management-2025-06-27"`

  - `"model-context-window-exceeded-2025-08-26"`

  - `"fast-mode-2026-02-01"`

  - `"output-300k-2026-03-24"`

  - `"user-profiles-2026-03-24"`

  - `"user-profiles-2026-08-18"`

  - `"user-profiles-2026-09-04"`

  - `"advisor-tool-2026-03-01"`

  - `"managed-agents-2026-04-01"`

  - `"dreaming-2026-04-21"`

  - `"thinking-token-count-2026-05-13"`

  - `"server-side-fallback-2026-06-01"`

  - `"server-side-fallback-2026-07-01"`

  - `"fallback-credit-2026-06-01"`

  - `"fallback-credit-2026-07-01"`

  - `"agent-memory-2026-07-22"`

  - `"mid-conversation-tool-changes-2026-07-01"`

  - `"compact-2026-01-12"`

  - `"computer-use-2025-11-24"`

  - `"mcp-tunnels-2026-06-22"`

  - `"structured-outputs-2025-11-13"`

  - `"task-budgets-2026-03-13"`

  - `"thinking-display-updates-2026-08-18"`

  - `"mid-conversation-output-config-2026-07-01"`

  - `"thinking-binding-controls-2026-08-01"`

  - `"mid-conversation-system-clear-at-2026-08-21"`

  - `"compact-2026-09-04"`

  - `"inline-tools-2026-09-15"`

  - `"mcp-client-2026-09-15"`

  - `"ce-plugins-2026-09-01"`

  - `"spend-limit-reads-2026-09-26"`

  - `"telemetry-destinations-2026-08-11"`

  - `"webhooks-2026-10-07"`

  - `"admin-user-sign-out-2026-10-08"`

  - `"message-threads-2026-08-12"`

  - `"analytics-usage-cost-2026-08-24"`

  - `"experimental-claude-tag-2026-10-21"`

  - `"admin-ip-allowlist-2026-10-22"`

  - `"ce-claude-code-managed-settings-2026-10-06"`

  - `"ce-connectors-2026-09-16"`

  - `"ce-project-tags-2026-10-09"`

  - `"efs-2026-10-01"`

  - `"google-managed-data-controls-2026-09-01"`

  - `"mcp-client-2026-11-21"`

  - `"platform-efs-attestation-2026-11-05"`

  - `"resumption-2026-10-08"`

  - `"thinking-display-titles-2026-12-01"`

  - `"user-profiles-billing-2026-10-01"`

### Returns

- `BetaManagedAgentsBedrockMemoryStore object`

  A `memory_store` on Amazon Bedrock: a named container for agent memories. Attach a store to a session via `resources[]`.

  - `type: "memory_store"`

  - `id: string`

    The unique ID of the memory store (`memstore_...`). Use it to attach the store to a session.

    pattern: ^memstore_(local_)?[0-9A-Za-z]{24}$

  - `archived_at: string or null`

    When the memory store was archived. Null if it hasn't been.

    format: date-time

  - `backend: BetaManagedAgentsMemoryStoreBackend`

    Where the store's memories are kept. It never changes.

    - `BetaManagedAgentsManagedMemoryStoreBackend object`

      The service manages the memories. You supply no S3 bucket, and nothing is mounted in the sandbox.

      - `type: "managed"`

  - `created_at: string`

    When the memory store was created.

    format: date-time

  - `created_by: BetaManagedAgentsCallerIdentity or null`

    The caller that created the memory store. Null when no creator was recorded.

    - `BetaManagedAgentsPersonActor object`

      A person who signed in through an identity provider.

      - `type: "person_actor"`

      - `issuer: string`

        The person's identity provider.

        maxLength: 512

      - `subject: string`

        The person's subject at that identity provider.

        maxLength: 1024

    - `BetaManagedAgentsRoleActor object`

      An IAM role.

      - `type: "role_actor"`

      - `arn: string`

        The IAM role's ARN.

        maxLength: 768

      - `role_id: string`

        The IAM role's unique ID.

        maxLength: 128

    - `BetaManagedAgentsIAMUserActor object`

      An IAM user.

      - `type: "iam_user_actor"`

      - `arn: string`

        The IAM user's ARN at the time of the request. Renaming the user changes its ARN and not its ID.

        maxLength: 768

      - `iam_user_id: string`

        The IAM user's unique ID.

        maxLength: 128

    - `BetaManagedAgentsRootUserActor object`

      The root user of an AWS account.

      - `type: "root_user_actor"`

      - `arn: string`

        The root user's ARN.

        maxLength: 768

  - `description: string`

    Free-text description of what the store contains. Empty string when unset.

  - `metadata: map[string]`

    Key-value pairs for your own use.

  - `name: string`

    Human-readable name for the store.

  - `resource_arn: string or null`

    ARN of the memory store itself, not of an IAM role. It never changes. Null for a store that was created without one.

    maxLength: 512

  - `updated_at: string`

    When the memory store was last changed. Archiving the store sets it too, the first time only.

    format: date-time

### Example

```bash
curl https://bedrock.$AWS_REGION.amazonaws.com/anthropic/v1/memory_stores/$MEMORY_STORE_ID/archive \
    -X POST \
    -H 'anthropic-version: 2026-10-21' \
    -H 'anthropic-beta: managed-agents-2026-04-01' \
    --aws-sigv4 "aws:amz:$AWS_REGION:bedrock" \
    --user "$AWS_ACCESS_KEY_ID:$AWS_SECRET_ACCESS_KEY" \
    -H "x-amz-security-token: $AWS_SESSION_TOKEN"
```

#### Response (200)

```json
{
  "id": "memstore_01Wf3kQ8tZxB2mVr7HcJ4aNd",
  "archived_at": null,
  "backend": {
    "type": "managed"
  },
  "created_at": "2026-03-15T10:00:00Z",
  "created_by": {
    "arn": "arn:aws:iam::111122223333:role/ExampleRole",
    "role_id": "AROAEXAMPLEID",
    "type": "role_actor"
  },
  "description": "Per-user preferences and project context.",
  "metadata": {},
  "name": "User Preferences",
  "resource_arn": null,
  "type": "memory_store",
  "updated_at": "2026-03-15T10:00:00Z"
}
```

## Domain types

### Beta Managed Agents Bedrock Memory Store

- `BetaManagedAgentsBedrockMemoryStore object`

  A `memory_store` on Amazon Bedrock: a named container for agent memories. Attach a store to a session via `resources[]`.

  - `type: "memory_store"`

  - `id: string`

    The unique ID of the memory store (`memstore_...`). Use it to attach the store to a session.

    pattern: ^memstore_(local_)?[0-9A-Za-z]{24}$

  - `archived_at: string or null`

    When the memory store was archived. Null if it hasn't been.

    format: date-time

  - `backend: BetaManagedAgentsMemoryStoreBackend`

    Where the store's memories are kept. It never changes.

    - `BetaManagedAgentsManagedMemoryStoreBackend object`

      The service manages the memories. You supply no S3 bucket, and nothing is mounted in the sandbox.

      - `type: "managed"`

  - `created_at: string`

    When the memory store was created.

    format: date-time

  - `created_by: BetaManagedAgentsCallerIdentity or null`

    The caller that created the memory store. Null when no creator was recorded.

    - `BetaManagedAgentsPersonActor object`

      A person who signed in through an identity provider.

      - `type: "person_actor"`

      - `issuer: string`

        The person's identity provider.

        maxLength: 512

      - `subject: string`

        The person's subject at that identity provider.

        maxLength: 1024

    - `BetaManagedAgentsRoleActor object`

      An IAM role.

      - `type: "role_actor"`

      - `arn: string`

        The IAM role's ARN.

        maxLength: 768

      - `role_id: string`

        The IAM role's unique ID.

        maxLength: 128

    - `BetaManagedAgentsIAMUserActor object`

      An IAM user.

      - `type: "iam_user_actor"`

      - `arn: string`

        The IAM user's ARN at the time of the request. Renaming the user changes its ARN and not its ID.

        maxLength: 768

      - `iam_user_id: string`

        The IAM user's unique ID.

        maxLength: 128

    - `BetaManagedAgentsRootUserActor object`

      The root user of an AWS account.

      - `type: "root_user_actor"`

      - `arn: string`

        The root user's ARN.

        maxLength: 768

  - `description: string`

    Free-text description of what the store contains. Empty string when unset.

  - `metadata: map[string]`

    Key-value pairs for your own use.

  - `name: string`

    Human-readable name for the store.

  - `resource_arn: string or null`

    ARN of the memory store itself, not of an IAM role. It never changes. Null for a store that was created without one.

    maxLength: 512

  - `updated_at: string`

    When the memory store was last changed. Archiving the store sets it too, the first time only.

    format: date-time

### Beta Managed Agents Bedrock Memory Store List Item

- `BetaManagedAgentsBedrockMemoryStoreListItem object`

  A `memory_store` on Amazon Bedrock, as the list of memory stores returns it. This item has only these fields. To read the other fields, such as `description`, `metadata` and `backend`, retrieve the store by its `id`.

  - `type: "memory_store"`

  - `id: string`

    The unique ID of the memory store (`memstore_...`). Use it to attach the store to a session.

    pattern: ^memstore_(local_)?[0-9A-Za-z]{24}$

  - `archived_at: string or null`

    When the memory store was archived. Null if it hasn't been.

    format: date-time

  - `created_at: string`

    When the memory store was created.

    format: date-time

  - `created_by_me: boolean`

    True when the caller that made this list request created the memory store. Otherwise false.

  - `name: string`

    Human-readable name for the store.

  - `resource_arn: string or null`

    ARN of the memory store itself, not of an IAM role. It never changes. Null for a store that was created without one.

    maxLength: 512

  - `updated_at: string`

    When the memory store was last changed. Archiving the store sets it too, the first time only.

    format: date-time

### Beta Managed Agents Managed Memory Store Backend

- `BetaManagedAgentsManagedMemoryStoreBackend object`

  The service manages the memories. You supply no S3 bucket, and nothing is mounted in the sandbox.

  - `type: "managed"`

### Beta Managed Agents Memory Store Backend

- `BetaManagedAgentsMemoryStoreBackend = BetaManagedAgentsManagedMemoryStoreBackend`

  Where a memory store's memories are kept. Set on create and never changed.

  - `BetaManagedAgentsManagedMemoryStoreBackend object`

    The service manages the memories. You supply no S3 bucket, and nothing is mounted in the sandbox.

    - `type: "managed"`

## Memory Stores › Memories

### Create a Memory

**POST** `/anthropic/v1/memory_stores/{memory_store_id}/memories`

Create a Memory

#### Path parameters

- `memory_store_id: string`

  The ID of the memory store to create the memory in (`memstore_...`).

#### Query parameters

- `view: optional BetaManagedAgentsMemoryView`

  Whether a `memory` or `memory_version` in the response includes its `content`. Defaults to `full` on retrieve operations and to `basic` on list, create, and update operations.

  With `full`, list operations return at most 20 items per page.

  - `"basic"`

    Return the object with `content` set to `null`. The `content_size_bytes` and `content_sha256` fields remain populated, so sync clients can diff without fetching content.

  - `"full"`

    Return the object with `content` populated. On list endpoints, `view=full` caps `limit` at 20.

#### Headers

- `"anthropic-version": optional string`

  The version of the Claude API you want to use.

  Read more about versioning and our version history [here](https://platform.claude.com/docs/en/api/versioning?sdk=http).

- `"anthropic-beta": optional array of AnthropicBeta`

  This endpoint is in beta: requests must send `managed-agents-2026-04-01` in this header.

  - `string`

  - `"computer-use-2024-10-22"`

  - `"computer-use-2025-01-24"`

  - `"output-128k-2025-02-19"`

  - `"mcp-client-2025-04-04"`

  - `"mcp-client-2025-11-20"`

  - `"dev-full-thinking-2025-05-14"`

  - `"interleaved-thinking-2025-05-14"`

  - `"code-execution-2025-05-22"`

  - `"context-1m-2025-08-07"`

  - `"context-management-2025-06-27"`

  - `"model-context-window-exceeded-2025-08-26"`

  - `"fast-mode-2026-02-01"`

  - `"output-300k-2026-03-24"`

  - `"user-profiles-2026-03-24"`

  - `"user-profiles-2026-08-18"`

  - `"user-profiles-2026-09-04"`

  - `"advisor-tool-2026-03-01"`

  - `"managed-agents-2026-04-01"`

  - `"dreaming-2026-04-21"`

  - `"thinking-token-count-2026-05-13"`

  - `"server-side-fallback-2026-06-01"`

  - `"server-side-fallback-2026-07-01"`

  - `"fallback-credit-2026-06-01"`

  - `"fallback-credit-2026-07-01"`

  - `"agent-memory-2026-07-22"`

  - `"mid-conversation-tool-changes-2026-07-01"`

  - `"compact-2026-01-12"`

  - `"computer-use-2025-11-24"`

  - `"mcp-tunnels-2026-06-22"`

  - `"structured-outputs-2025-11-13"`

  - `"task-budgets-2026-03-13"`

  - `"thinking-display-updates-2026-08-18"`

  - `"mid-conversation-output-config-2026-07-01"`

  - `"thinking-binding-controls-2026-08-01"`

  - `"mid-conversation-system-clear-at-2026-08-21"`

  - `"compact-2026-09-04"`

  - `"inline-tools-2026-09-15"`

  - `"mcp-client-2026-09-15"`

  - `"ce-plugins-2026-09-01"`

  - `"spend-limit-reads-2026-09-26"`

  - `"telemetry-destinations-2026-08-11"`

  - `"webhooks-2026-10-07"`

  - `"admin-user-sign-out-2026-10-08"`

  - `"message-threads-2026-08-12"`

  - `"analytics-usage-cost-2026-08-24"`

  - `"experimental-claude-tag-2026-10-21"`

  - `"admin-ip-allowlist-2026-10-22"`

  - `"ce-claude-code-managed-settings-2026-10-06"`

  - `"ce-connectors-2026-09-16"`

  - `"ce-project-tags-2026-10-09"`

  - `"efs-2026-10-01"`

  - `"google-managed-data-controls-2026-09-01"`

  - `"mcp-client-2026-11-21"`

  - `"platform-efs-attestation-2026-11-05"`

  - `"resumption-2026-10-08"`

  - `"thinking-display-titles-2026-12-01"`

  - `"user-profiles-billing-2026-10-01"`

#### Body parameters

- `content: string or null`

  The UTF-8 text content of the new memory. Pass `""` to create an empty memory.

  The maximum size is 100 kB (102,400 bytes).

- `path: string`

  The path of the new memory, such as `/projects/foo/notes.md`. Paths are case-sensitive.

  A path starts with `/` and has 1 to 20 segments. A segment can't be empty and can't be `.` or `..`. A path can't contain control characters, format characters, or the line and paragraph separators U+2028 and U+2029. It must be in Unicode Normalization Form C and at most 1,024 bytes long.

  minLength: 2, maxLength: 1024, pattern: ^(/[^/ ]+)+$

#### Returns

- `BetaManagedAgentsMemory object`

  A text document at a path inside a memory store.

  `content` is `null` when the response uses `view=basic`. `content_size_bytes` and `content_sha256` are always set, so you can detect changes without fetching the content. To retrieve, update, or delete a memory, pass its ID, which stays the same when its path changes.

  See the [memory guide](https://platform.claude.com/docs/en/managed-agents/memory?sdk=http#view-and-edit-memories) to learn more about working with memories.

  - `type: "memory"`

  - `id: string`

    The unique ID of the memory (`mem_...`). It stays the same when the memory's path changes.

    To retrieve, update, or delete the memory, pass this ID.

  - `content_sha256: string`

    Lowercase hex SHA-256 digest of the UTF-8 `content` bytes (64 characters). The server applies no normalization, so clients can compute the same hash locally for staleness checks and as the value for a `content_sha256` precondition on update. Always populated, regardless of `view`.

  - `content_size_bytes: number`

    The size of the memory's `content` in UTF-8 bytes. It is set regardless of `view`.

    format: int32

  - `created_at: string`

    When this memory was created, in RFC 3339 format.

    format: date-time

  - `memory_store_id: string`

    ID of the memory store this memory belongs to (a `memstore_...` value).

  - `memory_version_id: string`

    The ID of the memory version that holds the memory's current content (`memver_...`).

    Memory versions don't have a flag that marks the latest one. Compare their IDs with this field instead.

    See the [memory guide](https://platform.claude.com/docs/en/managed-agents/memory?sdk=http#audit-memory-changes) to learn more about memory versions.

  - `path: string`

    Hierarchical path of the memory within the store, e.g. `/projects/foo/notes.md`. Always starts with `/`. Paths are case-sensitive and unique within a store. Maximum 1,024 bytes.

  - `updated_at: string`

    When the memory was last changed, in RFC 3339.

    To find out who made the change, look at `created_by` on the memory version that `memory_version_id` references.

    format: date-time

  - `content: optional string or null`

    The memory's UTF-8 text content, or `null` when the response uses `view=basic`.

    The maximum size is 100 kB (102,400 bytes).

#### Example

```bash
curl https://bedrock.$AWS_REGION.amazonaws.com/anthropic/v1/memory_stores/$MEMORY_STORE_ID/memories \
    -H 'Content-Type: application/json' \
    -H 'anthropic-version: 2026-10-21' \
    -H 'anthropic-beta: managed-agents-2026-04-01' \
    --aws-sigv4 "aws:amz:$AWS_REGION:bedrock" \
    --user "$AWS_ACCESS_KEY_ID:$AWS_SECRET_ACCESS_KEY" \
    -H "x-amz-security-token: $AWS_SESSION_TOKEN" \
    -d '{
          "content": "content",
          "path": "/P"
        }'
```

##### Response (200)

```json
{
  "id": "id",
  "content_sha256": "content_sha256",
  "content_size_bytes": 0,
  "created_at": "2019-12-27T18:11:19.117Z",
  "memory_store_id": "memory_store_id",
  "memory_version_id": "memory_version_id",
  "path": "path",
  "type": "memory",
  "updated_at": "2019-12-27T18:11:19.117Z",
  "content": "content"
}
```

### List Memories

**GET** `/anthropic/v1/memory_stores/{memory_store_id}/memories`

List Memories

#### Path parameters

- `memory_store_id: string`

  The ID of the memory store to list memories from (`memstore_...`).

#### Query parameters

- `depth: optional number`

  How far below `path_prefix` to list. Defaults to `0`, which lists every memory below the prefix.

  Pass `1` to list only the direct children. Deeper memories are then grouped into `memory_prefix` items.

  format: int32, maximum: 1

- `limit: optional number`

  The maximum number of items to return per page, from 1 to 100. Defaults to 20.

  With `view=full`, a page holds at most 20 items. `memory` and `memory_prefix` items both count toward the limit.

  format: int32

- `page: optional string`

  The `next_page` value from a previous response, to get the next page. Omit it to get the first page.

- `path_prefix: optional string`

  Return only memories whose path starts with this prefix, such as `/notes/`. This value appears in request URLs. Do not include secrets or personally identifiable information.

  Omit it to list the whole store. The prefix must end with `/` and matches whole segments, so `/notes/` matches `/notes/todo.md` but not `/notes-archive/todo.md`.

- `view: optional BetaManagedAgentsMemoryView`

  Whether each memory in the response includes `content`. Defaults to `basic`, which sets it to `null`.

  With `full`, a page holds at most 20 items.

  - `"basic"`

    Return the object with `content` set to `null`. The `content_size_bytes` and `content_sha256` fields remain populated, so sync clients can diff without fetching content.

  - `"full"`

    Return the object with `content` populated. On list endpoints, `view=full` caps `limit` at 20.

#### Headers

- `"anthropic-version": optional string`

  The version of the Claude API you want to use.

  Read more about versioning and our version history [here](https://platform.claude.com/docs/en/api/versioning?sdk=http).

- `"anthropic-beta": optional array of AnthropicBeta`

  This endpoint is in beta: requests must send `managed-agents-2026-04-01` in this header.

  - `string`

  - `"computer-use-2024-10-22"`

  - `"computer-use-2025-01-24"`

  - `"output-128k-2025-02-19"`

  - `"mcp-client-2025-04-04"`

  - `"mcp-client-2025-11-20"`

  - `"dev-full-thinking-2025-05-14"`

  - `"interleaved-thinking-2025-05-14"`

  - `"code-execution-2025-05-22"`

  - `"context-1m-2025-08-07"`

  - `"context-management-2025-06-27"`

  - `"model-context-window-exceeded-2025-08-26"`

  - `"fast-mode-2026-02-01"`

  - `"output-300k-2026-03-24"`

  - `"user-profiles-2026-03-24"`

  - `"user-profiles-2026-08-18"`

  - `"user-profiles-2026-09-04"`

  - `"advisor-tool-2026-03-01"`

  - `"managed-agents-2026-04-01"`

  - `"dreaming-2026-04-21"`

  - `"thinking-token-count-2026-05-13"`

  - `"server-side-fallback-2026-06-01"`

  - `"server-side-fallback-2026-07-01"`

  - `"fallback-credit-2026-06-01"`

  - `"fallback-credit-2026-07-01"`

  - `"agent-memory-2026-07-22"`

  - `"mid-conversation-tool-changes-2026-07-01"`

  - `"compact-2026-01-12"`

  - `"computer-use-2025-11-24"`

  - `"mcp-tunnels-2026-06-22"`

  - `"structured-outputs-2025-11-13"`

  - `"task-budgets-2026-03-13"`

  - `"thinking-display-updates-2026-08-18"`

  - `"mid-conversation-output-config-2026-07-01"`

  - `"thinking-binding-controls-2026-08-01"`

  - `"mid-conversation-system-clear-at-2026-08-21"`

  - `"compact-2026-09-04"`

  - `"inline-tools-2026-09-15"`

  - `"mcp-client-2026-09-15"`

  - `"ce-plugins-2026-09-01"`

  - `"spend-limit-reads-2026-09-26"`

  - `"telemetry-destinations-2026-08-11"`

  - `"webhooks-2026-10-07"`

  - `"admin-user-sign-out-2026-10-08"`

  - `"message-threads-2026-08-12"`

  - `"analytics-usage-cost-2026-08-24"`

  - `"experimental-claude-tag-2026-10-21"`

  - `"admin-ip-allowlist-2026-10-22"`

  - `"ce-claude-code-managed-settings-2026-10-06"`

  - `"ce-connectors-2026-09-16"`

  - `"ce-project-tags-2026-10-09"`

  - `"efs-2026-10-01"`

  - `"google-managed-data-controls-2026-09-01"`

  - `"mcp-client-2026-11-21"`

  - `"platform-efs-attestation-2026-11-05"`

  - `"resumption-2026-10-08"`

  - `"thinking-display-titles-2026-12-01"`

  - `"user-profiles-billing-2026-10-01"`

#### Returns

- `data: optional array of BetaManagedAgentsMemoryListItem`

  One page of results. Each item is either a `memory` object or, when `depth` was set, a `memory_prefix` rollup marker. Items are returned in a stable, server-defined order.

  - `BetaManagedAgentsMemory object`

    A text document at a path inside a memory store.

    `content` is `null` when the response uses `view=basic`. `content_size_bytes` and `content_sha256` are always set, so you can detect changes without fetching the content. To retrieve, update, or delete a memory, pass its ID, which stays the same when its path changes.

    See the [memory guide](https://platform.claude.com/docs/en/managed-agents/memory?sdk=http#view-and-edit-memories) to learn more about working with memories.

    - `type: "memory"`

    - `id: string`

      The unique ID of the memory (`mem_...`). It stays the same when the memory's path changes.

      To retrieve, update, or delete the memory, pass this ID.

    - `content_sha256: string`

      Lowercase hex SHA-256 digest of the UTF-8 `content` bytes (64 characters). The server applies no normalization, so clients can compute the same hash locally for staleness checks and as the value for a `content_sha256` precondition on update. Always populated, regardless of `view`.

    - `content_size_bytes: number`

      The size of the memory's `content` in UTF-8 bytes. It is set regardless of `view`.

      format: int32

    - `created_at: string`

      When this memory was created, in RFC 3339 format.

      format: date-time

    - `memory_store_id: string`

      ID of the memory store this memory belongs to (a `memstore_...` value).

    - `memory_version_id: string`

      The ID of the memory version that holds the memory's current content (`memver_...`).

      Memory versions don't have a flag that marks the latest one. Compare their IDs with this field instead.

      See the [memory guide](https://platform.claude.com/docs/en/managed-agents/memory?sdk=http#audit-memory-changes) to learn more about memory versions.

    - `path: string`

      Hierarchical path of the memory within the store, e.g. `/projects/foo/notes.md`. Always starts with `/`. Paths are case-sensitive and unique within a store. Maximum 1,024 bytes.

    - `updated_at: string`

      When the memory was last changed, in RFC 3339.

      To find out who made the change, look at `created_by` on the memory version that `memory_version_id` references.

      format: date-time

    - `content: optional string or null`

      The memory's UTF-8 text content, or `null` when the response uses `view=basic`.

      The maximum size is 100 kB (102,400 bytes).

  - `BetaManagedAgentsMemoryPrefix object`

    A directory marker that [List Memories](https://platform.claude.com/docs/en/api/beta/memory_stores/memories/list?sdk=http) returns instead of the memories below the requested `depth`.

    It stands for one or more memories whose paths start with `path`. It isn't a stored object and doesn't have an ID. Each marker counts toward the page `limit`.

    - `type: "memory_prefix"`

    - `path: string`

      The rolled-up path prefix, including a trailing `/` (e.g. `/projects/foo/`). Pass this value as `path_prefix` on a subsequent list call to drill into the directory.

- `next_page: optional string or null`

  The value to pass as `page` to get the next page, or `null` if there are no more results.

#### Example

```bash
curl https://bedrock.$AWS_REGION.amazonaws.com/anthropic/v1/memory_stores/$MEMORY_STORE_ID/memories \
    -H 'anthropic-version: 2026-10-21' \
    -H 'anthropic-beta: managed-agents-2026-04-01' \
    --aws-sigv4 "aws:amz:$AWS_REGION:bedrock" \
    --user "$AWS_ACCESS_KEY_ID:$AWS_SECRET_ACCESS_KEY" \
    -H "x-amz-security-token: $AWS_SESSION_TOKEN"
```

##### Response (200)

```json
{
  "data": [
    {
      "id": "mem_011CZkZ9X2dpNyB6YbtxvB6e",
      "content_sha256": "ba7936d94c84d948a2232088f78228f175df6a8353b2d5bc9228eee5794a0024",
      "content_size_bytes": 28,
      "created_at": "2026-03-15T10:00:00Z",
      "memory_store_id": "memstore_01Wf3kQ8tZxB2mVr7HcJ4aNd",
      "memory_version_id": "memver_011CZkZBJq5dWxk9fVLNcPht",
      "path": "/preferences/formatting.md",
      "type": "memory",
      "updated_at": "2026-03-15T10:00:00Z",
      "content": null
    }
  ],
  "next_page": "page_MjAyNS0wNS0xNFQwMDowMDowMFo="
}
```

### Retrieve a Memory

**GET** `/anthropic/v1/memory_stores/{memory_store_id}/memories/{memory_id}`

Retrieve a Memory

#### Path parameters

- `memory_store_id: string`

  The ID of the memory store that holds the memory (`memstore_...`).

- `memory_id: string`

  The ID of the memory to retrieve (`mem_...`).

#### Query parameters

- `view: optional BetaManagedAgentsMemoryView`

  Whether a `memory` or `memory_version` in the response includes its `content`. Defaults to `full` on retrieve operations and to `basic` on list, create, and update operations.

  With `full`, list operations return at most 20 items per page.

  - `"basic"`

    Return the object with `content` set to `null`. The `content_size_bytes` and `content_sha256` fields remain populated, so sync clients can diff without fetching content.

  - `"full"`

    Return the object with `content` populated. On list endpoints, `view=full` caps `limit` at 20.

#### Headers

- `"anthropic-version": optional string`

  The version of the Claude API you want to use.

  Read more about versioning and our version history [here](https://platform.claude.com/docs/en/api/versioning?sdk=http).

- `"anthropic-beta": optional array of AnthropicBeta`

  This endpoint is in beta: requests must send `managed-agents-2026-04-01` in this header.

  - `string`

  - `"computer-use-2024-10-22"`

  - `"computer-use-2025-01-24"`

  - `"output-128k-2025-02-19"`

  - `"mcp-client-2025-04-04"`

  - `"mcp-client-2025-11-20"`

  - `"dev-full-thinking-2025-05-14"`

  - `"interleaved-thinking-2025-05-14"`

  - `"code-execution-2025-05-22"`

  - `"context-1m-2025-08-07"`

  - `"context-management-2025-06-27"`

  - `"model-context-window-exceeded-2025-08-26"`

  - `"fast-mode-2026-02-01"`

  - `"output-300k-2026-03-24"`

  - `"user-profiles-2026-03-24"`

  - `"user-profiles-2026-08-18"`

  - `"user-profiles-2026-09-04"`

  - `"advisor-tool-2026-03-01"`

  - `"managed-agents-2026-04-01"`

  - `"dreaming-2026-04-21"`

  - `"thinking-token-count-2026-05-13"`

  - `"server-side-fallback-2026-06-01"`

  - `"server-side-fallback-2026-07-01"`

  - `"fallback-credit-2026-06-01"`

  - `"fallback-credit-2026-07-01"`

  - `"agent-memory-2026-07-22"`

  - `"mid-conversation-tool-changes-2026-07-01"`

  - `"compact-2026-01-12"`

  - `"computer-use-2025-11-24"`

  - `"mcp-tunnels-2026-06-22"`

  - `"structured-outputs-2025-11-13"`

  - `"task-budgets-2026-03-13"`

  - `"thinking-display-updates-2026-08-18"`

  - `"mid-conversation-output-config-2026-07-01"`

  - `"thinking-binding-controls-2026-08-01"`

  - `"mid-conversation-system-clear-at-2026-08-21"`

  - `"compact-2026-09-04"`

  - `"inline-tools-2026-09-15"`

  - `"mcp-client-2026-09-15"`

  - `"ce-plugins-2026-09-01"`

  - `"spend-limit-reads-2026-09-26"`

  - `"telemetry-destinations-2026-08-11"`

  - `"webhooks-2026-10-07"`

  - `"admin-user-sign-out-2026-10-08"`

  - `"message-threads-2026-08-12"`

  - `"analytics-usage-cost-2026-08-24"`

  - `"experimental-claude-tag-2026-10-21"`

  - `"admin-ip-allowlist-2026-10-22"`

  - `"ce-claude-code-managed-settings-2026-10-06"`

  - `"ce-connectors-2026-09-16"`

  - `"ce-project-tags-2026-10-09"`

  - `"efs-2026-10-01"`

  - `"google-managed-data-controls-2026-09-01"`

  - `"mcp-client-2026-11-21"`

  - `"platform-efs-attestation-2026-11-05"`

  - `"resumption-2026-10-08"`

  - `"thinking-display-titles-2026-12-01"`

  - `"user-profiles-billing-2026-10-01"`

#### Returns

- `BetaManagedAgentsMemory object`

  A text document at a path inside a memory store.

  `content` is `null` when the response uses `view=basic`. `content_size_bytes` and `content_sha256` are always set, so you can detect changes without fetching the content. To retrieve, update, or delete a memory, pass its ID, which stays the same when its path changes.

  See the [memory guide](https://platform.claude.com/docs/en/managed-agents/memory?sdk=http#view-and-edit-memories) to learn more about working with memories.

  - `type: "memory"`

  - `id: string`

    The unique ID of the memory (`mem_...`). It stays the same when the memory's path changes.

    To retrieve, update, or delete the memory, pass this ID.

  - `content_sha256: string`

    Lowercase hex SHA-256 digest of the UTF-8 `content` bytes (64 characters). The server applies no normalization, so clients can compute the same hash locally for staleness checks and as the value for a `content_sha256` precondition on update. Always populated, regardless of `view`.

  - `content_size_bytes: number`

    The size of the memory's `content` in UTF-8 bytes. It is set regardless of `view`.

    format: int32

  - `created_at: string`

    When this memory was created, in RFC 3339 format.

    format: date-time

  - `memory_store_id: string`

    ID of the memory store this memory belongs to (a `memstore_...` value).

  - `memory_version_id: string`

    The ID of the memory version that holds the memory's current content (`memver_...`).

    Memory versions don't have a flag that marks the latest one. Compare their IDs with this field instead.

    See the [memory guide](https://platform.claude.com/docs/en/managed-agents/memory?sdk=http#audit-memory-changes) to learn more about memory versions.

  - `path: string`

    Hierarchical path of the memory within the store, e.g. `/projects/foo/notes.md`. Always starts with `/`. Paths are case-sensitive and unique within a store. Maximum 1,024 bytes.

  - `updated_at: string`

    When the memory was last changed, in RFC 3339.

    To find out who made the change, look at `created_by` on the memory version that `memory_version_id` references.

    format: date-time

  - `content: optional string or null`

    The memory's UTF-8 text content, or `null` when the response uses `view=basic`.

    The maximum size is 100 kB (102,400 bytes).

#### Example

```bash
curl https://bedrock.$AWS_REGION.amazonaws.com/anthropic/v1/memory_stores/$MEMORY_STORE_ID/memories/$MEMORY_ID \
    -H 'anthropic-version: 2026-10-21' \
    -H 'anthropic-beta: managed-agents-2026-04-01' \
    --aws-sigv4 "aws:amz:$AWS_REGION:bedrock" \
    --user "$AWS_ACCESS_KEY_ID:$AWS_SECRET_ACCESS_KEY" \
    -H "x-amz-security-token: $AWS_SESSION_TOKEN"
```

##### Response (200)

```json
{
  "id": "id",
  "content_sha256": "content_sha256",
  "content_size_bytes": 0,
  "created_at": "2019-12-27T18:11:19.117Z",
  "memory_store_id": "memory_store_id",
  "memory_version_id": "memory_version_id",
  "path": "path",
  "type": "memory",
  "updated_at": "2019-12-27T18:11:19.117Z",
  "content": "content"
}
```

### Update a Memory

**POST** `/anthropic/v1/memory_stores/{memory_store_id}/memories/{memory_id}`

Update a Memory

#### Path parameters

- `memory_store_id: string`

  The ID of the memory store that holds the memory (`memstore_...`).

- `memory_id: string`

  The ID of the memory to update (`mem_...`).

#### Query parameters

- `view: optional BetaManagedAgentsMemoryView`

  Whether a `memory` or `memory_version` in the response includes its `content`. Defaults to `full` on retrieve operations and to `basic` on list, create, and update operations.

  With `full`, list operations return at most 20 items per page.

  - `"basic"`

    Return the object with `content` set to `null`. The `content_size_bytes` and `content_sha256` fields remain populated, so sync clients can diff without fetching content.

  - `"full"`

    Return the object with `content` populated. On list endpoints, `view=full` caps `limit` at 20.

#### Headers

- `"anthropic-version": optional string`

  The version of the Claude API you want to use.

  Read more about versioning and our version history [here](https://platform.claude.com/docs/en/api/versioning?sdk=http).

- `"anthropic-beta": optional array of AnthropicBeta`

  This endpoint is in beta: requests must send `managed-agents-2026-04-01` in this header.

  - `string`

  - `"computer-use-2024-10-22"`

  - `"computer-use-2025-01-24"`

  - `"output-128k-2025-02-19"`

  - `"mcp-client-2025-04-04"`

  - `"mcp-client-2025-11-20"`

  - `"dev-full-thinking-2025-05-14"`

  - `"interleaved-thinking-2025-05-14"`

  - `"code-execution-2025-05-22"`

  - `"context-1m-2025-08-07"`

  - `"context-management-2025-06-27"`

  - `"model-context-window-exceeded-2025-08-26"`

  - `"fast-mode-2026-02-01"`

  - `"output-300k-2026-03-24"`

  - `"user-profiles-2026-03-24"`

  - `"user-profiles-2026-08-18"`

  - `"user-profiles-2026-09-04"`

  - `"advisor-tool-2026-03-01"`

  - `"managed-agents-2026-04-01"`

  - `"dreaming-2026-04-21"`

  - `"thinking-token-count-2026-05-13"`

  - `"server-side-fallback-2026-06-01"`

  - `"server-side-fallback-2026-07-01"`

  - `"fallback-credit-2026-06-01"`

  - `"fallback-credit-2026-07-01"`

  - `"agent-memory-2026-07-22"`

  - `"mid-conversation-tool-changes-2026-07-01"`

  - `"compact-2026-01-12"`

  - `"computer-use-2025-11-24"`

  - `"mcp-tunnels-2026-06-22"`

  - `"structured-outputs-2025-11-13"`

  - `"task-budgets-2026-03-13"`

  - `"thinking-display-updates-2026-08-18"`

  - `"mid-conversation-output-config-2026-07-01"`

  - `"thinking-binding-controls-2026-08-01"`

  - `"mid-conversation-system-clear-at-2026-08-21"`

  - `"compact-2026-09-04"`

  - `"inline-tools-2026-09-15"`

  - `"mcp-client-2026-09-15"`

  - `"ce-plugins-2026-09-01"`

  - `"spend-limit-reads-2026-09-26"`

  - `"telemetry-destinations-2026-08-11"`

  - `"webhooks-2026-10-07"`

  - `"admin-user-sign-out-2026-10-08"`

  - `"message-threads-2026-08-12"`

  - `"analytics-usage-cost-2026-08-24"`

  - `"experimental-claude-tag-2026-10-21"`

  - `"admin-ip-allowlist-2026-10-22"`

  - `"ce-claude-code-managed-settings-2026-10-06"`

  - `"ce-connectors-2026-09-16"`

  - `"ce-project-tags-2026-10-09"`

  - `"efs-2026-10-01"`

  - `"google-managed-data-controls-2026-09-01"`

  - `"mcp-client-2026-11-21"`

  - `"platform-efs-attestation-2026-11-05"`

  - `"resumption-2026-10-08"`

  - `"thinking-display-titles-2026-12-01"`

  - `"user-profiles-billing-2026-10-01"`

#### Body parameters

- `content: optional string or null`

  New UTF-8 text content for the memory. Maximum 100 kB (102,400 bytes). Omit to leave the content unchanged (e.g., for a rename-only update).

- `path: optional string or null`

  The new path of the memory, which renames it. Omit it to keep the current path.

  The memory keeps its `id`. A path starts with `/` and has 1 to 20 segments. A segment can't be empty and can't be `.` or `..`. A path can't contain control characters, format characters, or the line and paragraph separators U+2028 and U+2029. It must be in Unicode Normalization Form C and at most 1,024 bytes long. Paths are case-sensitive.

  minLength: 2, maxLength: 1024, pattern: ^(/[^/ ]+)+$

- `precondition: optional BetaManagedAgentsPrecondition`

  The condition that the memory must meet for the update to apply. Omit it to update unconditionally.

  If the condition fails, the request fails with HTTP status 409.

  - `type: "content_sha256"`

  - `content_sha256: optional string`

    Expected `content_sha256` of the stored memory (64 lowercase hexadecimal characters). Typically the `content_sha256` returned by a prior read or list call. Because the server applies no content normalization, clients can also compute this locally as the SHA-256 of the UTF-8 content bytes.

    pattern: ^[a-f0-9]{64}$

#### Returns

- `BetaManagedAgentsMemory object`

  A text document at a path inside a memory store.

  `content` is `null` when the response uses `view=basic`. `content_size_bytes` and `content_sha256` are always set, so you can detect changes without fetching the content. To retrieve, update, or delete a memory, pass its ID, which stays the same when its path changes.

  See the [memory guide](https://platform.claude.com/docs/en/managed-agents/memory?sdk=http#view-and-edit-memories) to learn more about working with memories.

  - `type: "memory"`

  - `id: string`

    The unique ID of the memory (`mem_...`). It stays the same when the memory's path changes.

    To retrieve, update, or delete the memory, pass this ID.

  - `content_sha256: string`

    Lowercase hex SHA-256 digest of the UTF-8 `content` bytes (64 characters). The server applies no normalization, so clients can compute the same hash locally for staleness checks and as the value for a `content_sha256` precondition on update. Always populated, regardless of `view`.

  - `content_size_bytes: number`

    The size of the memory's `content` in UTF-8 bytes. It is set regardless of `view`.

    format: int32

  - `created_at: string`

    When this memory was created, in RFC 3339 format.

    format: date-time

  - `memory_store_id: string`

    ID of the memory store this memory belongs to (a `memstore_...` value).

  - `memory_version_id: string`

    The ID of the memory version that holds the memory's current content (`memver_...`).

    Memory versions don't have a flag that marks the latest one. Compare their IDs with this field instead.

    See the [memory guide](https://platform.claude.com/docs/en/managed-agents/memory?sdk=http#audit-memory-changes) to learn more about memory versions.

  - `path: string`

    Hierarchical path of the memory within the store, e.g. `/projects/foo/notes.md`. Always starts with `/`. Paths are case-sensitive and unique within a store. Maximum 1,024 bytes.

  - `updated_at: string`

    When the memory was last changed, in RFC 3339.

    To find out who made the change, look at `created_by` on the memory version that `memory_version_id` references.

    format: date-time

  - `content: optional string or null`

    The memory's UTF-8 text content, or `null` when the response uses `view=basic`.

    The maximum size is 100 kB (102,400 bytes).

#### Example

```bash
curl https://bedrock.$AWS_REGION.amazonaws.com/anthropic/v1/memory_stores/$MEMORY_STORE_ID/memories/$MEMORY_ID \
    -H 'Content-Type: application/json' \
    -H 'anthropic-version: 2026-10-21' \
    -H 'anthropic-beta: managed-agents-2026-04-01' \
    --aws-sigv4 "aws:amz:$AWS_REGION:bedrock" \
    --user "$AWS_ACCESS_KEY_ID:$AWS_SECRET_ACCESS_KEY" \
    -H "x-amz-security-token: $AWS_SESSION_TOKEN" \
    -d '{}'
```

##### Response (200)

```json
{
  "id": "id",
  "content_sha256": "content_sha256",
  "content_size_bytes": 0,
  "created_at": "2019-12-27T18:11:19.117Z",
  "memory_store_id": "memory_store_id",
  "memory_version_id": "memory_version_id",
  "path": "path",
  "type": "memory",
  "updated_at": "2019-12-27T18:11:19.117Z",
  "content": "content"
}
```

### Delete a Memory

**DELETE** `/anthropic/v1/memory_stores/{memory_store_id}/memories/{memory_id}`

Delete a Memory

#### Path parameters

- `memory_store_id: string`

  The ID of the memory store that holds the memory (`memstore_...`).

- `memory_id: string`

  The ID of the memory to delete (`mem_...`).

#### Query parameters

- `expected_content_sha256: optional string`

  Delete the memory only if its current `content_sha256` equals this value, given as 64 lowercase hexadecimal characters. Omit it to delete unconditionally. If the hashes differ, the request fails with HTTP status 409 and nothing is deleted.

#### Headers

- `"anthropic-version": optional string`

  The version of the Claude API you want to use.

  Read more about versioning and our version history [here](https://platform.claude.com/docs/en/api/versioning?sdk=http).

- `"anthropic-beta": optional array of AnthropicBeta`

  This endpoint is in beta: requests must send `managed-agents-2026-04-01` in this header.

  - `string`

  - `"computer-use-2024-10-22"`

  - `"computer-use-2025-01-24"`

  - `"output-128k-2025-02-19"`

  - `"mcp-client-2025-04-04"`

  - `"mcp-client-2025-11-20"`

  - `"dev-full-thinking-2025-05-14"`

  - `"interleaved-thinking-2025-05-14"`

  - `"code-execution-2025-05-22"`

  - `"context-1m-2025-08-07"`

  - `"context-management-2025-06-27"`

  - `"model-context-window-exceeded-2025-08-26"`

  - `"fast-mode-2026-02-01"`

  - `"output-300k-2026-03-24"`

  - `"user-profiles-2026-03-24"`

  - `"user-profiles-2026-08-18"`

  - `"user-profiles-2026-09-04"`

  - `"advisor-tool-2026-03-01"`

  - `"managed-agents-2026-04-01"`

  - `"dreaming-2026-04-21"`

  - `"thinking-token-count-2026-05-13"`

  - `"server-side-fallback-2026-06-01"`

  - `"server-side-fallback-2026-07-01"`

  - `"fallback-credit-2026-06-01"`

  - `"fallback-credit-2026-07-01"`

  - `"agent-memory-2026-07-22"`

  - `"mid-conversation-tool-changes-2026-07-01"`

  - `"compact-2026-01-12"`

  - `"computer-use-2025-11-24"`

  - `"mcp-tunnels-2026-06-22"`

  - `"structured-outputs-2025-11-13"`

  - `"task-budgets-2026-03-13"`

  - `"thinking-display-updates-2026-08-18"`

  - `"mid-conversation-output-config-2026-07-01"`

  - `"thinking-binding-controls-2026-08-01"`

  - `"mid-conversation-system-clear-at-2026-08-21"`

  - `"compact-2026-09-04"`

  - `"inline-tools-2026-09-15"`

  - `"mcp-client-2026-09-15"`

  - `"ce-plugins-2026-09-01"`

  - `"spend-limit-reads-2026-09-26"`

  - `"telemetry-destinations-2026-08-11"`

  - `"webhooks-2026-10-07"`

  - `"admin-user-sign-out-2026-10-08"`

  - `"message-threads-2026-08-12"`

  - `"analytics-usage-cost-2026-08-24"`

  - `"experimental-claude-tag-2026-10-21"`

  - `"admin-ip-allowlist-2026-10-22"`

  - `"ce-claude-code-managed-settings-2026-10-06"`

  - `"ce-connectors-2026-09-16"`

  - `"ce-project-tags-2026-10-09"`

  - `"efs-2026-10-01"`

  - `"google-managed-data-controls-2026-09-01"`

  - `"mcp-client-2026-11-21"`

  - `"platform-efs-attestation-2026-11-05"`

  - `"resumption-2026-10-08"`

  - `"thinking-display-titles-2026-12-01"`

  - `"user-profiles-billing-2026-10-01"`

#### Returns

- `BetaManagedAgentsDeletedMemory object`

  The confirmation that [Delete a Memory](https://platform.claude.com/docs/en/api/beta/memory_stores/memories/delete?sdk=http) returns.

  Deleting a memory doesn't delete its versions. [List Memory Versions](https://platform.claude.com/docs/en/api/beta/memory_stores/memory_versions/list?sdk=http) returns them while they are retained: each version is kept for at least the version retention period after it was written, unless the store itself is deleted.

  See the [memory guide](https://platform.claude.com/docs/en/managed-agents/memory?sdk=http#audit-memory-changes) to learn more about how long versions are kept.

  - `type: "memory_deleted"`

  - `memory_id: string`

    ID of the deleted memory (a `mem_...` value).

  - `id: string`

    **Deprecated**: Use `memory_id` instead.

    ID of the deleted memory (a `mem_...` value).

#### Example

```bash
curl https://bedrock.$AWS_REGION.amazonaws.com/anthropic/v1/memory_stores/$MEMORY_STORE_ID/memories/$MEMORY_ID \
    -X DELETE \
    -H 'anthropic-version: 2026-10-21' \
    -H 'anthropic-beta: managed-agents-2026-04-01' \
    --aws-sigv4 "aws:amz:$AWS_REGION:bedrock" \
    --user "$AWS_ACCESS_KEY_ID:$AWS_SECRET_ACCESS_KEY" \
    -H "x-amz-security-token: $AWS_SESSION_TOKEN"
```

##### Response (200)

```json
{
  "id": "id",
  "memory_id": "memory_id",
  "type": "memory_deleted"
}
```

## Memory Stores › Memory Versions

### List Memory Versions

**GET** `/anthropic/v1/memory_stores/{memory_store_id}/memory_versions`

List Memory Versions

#### Path parameters

- `memory_store_id: string`

  The ID of the memory store whose version history to list (`memstore_...`).

#### Query parameters

- `"created_at[gte]": optional string`

  Return versions created at or after this time (inclusive).

  format: date-time

- `"created_at[lte]": optional string`

  Return versions created at or before this time (inclusive).

  format: date-time

- `created_by_me: optional boolean`

  When true, returns only versions that the caller wrote through the API. Default: false.

- `limit: optional number`

  The maximum number of versions to return per page, from 1 to 100. Defaults to 20. With `view=full`, a page holds at most 20 versions.

  format: int32

- `memory_id: optional string`

  Return only versions of the memory with this ID (`mem_...`). The filter follows renames and still works after the memory is deleted.

- `operation: optional BetaManagedAgentsMemoryVersionOperation`

  Return only versions that record this kind of change.

  - `"created"`

    The memory was created. The first version in any memory's lineage.

  - `"modified"`

    The memory's `content`, `path`, or both were changed via update. Writes the agent makes through the filesystem mount also appear as `modified`.

  - `"deleted"`

    The memory was deleted. The `content`, `content_size_bytes`, and `content_sha256` fields are `null` on this version. The preceding version, while it is retained, records the deleted content's size and hash.

- `page: optional string`

  Opaque pagination cursor from a previous response.

- `session_id: optional string`

  Return only versions that an agent of the session with this ID wrote.

- `session_thread_id: optional string`

  Return only versions that the agent of the thread with this ID wrote.

- `tool_use_id: optional string`

  Return only the version that the tool call with this `agent.tool_use` event ID appended, if it appended one.

- `view: optional BetaManagedAgentsMemoryView`

  Whether a `memory` or `memory_version` in the response includes its `content`. Defaults to `full` on retrieve operations and to `basic` on list, create, and update operations.

  With `full`, list operations return at most 20 items per page.

  - `"basic"`

    Return the object with `content` set to `null`. The `content_size_bytes` and `content_sha256` fields remain populated, so sync clients can diff without fetching content.

  - `"full"`

    Return the object with `content` populated. On list endpoints, `view=full` caps `limit` at 20.

#### Headers

- `"anthropic-version": optional string`

  The version of the Claude API you want to use.

  Read more about versioning and our version history [here](https://platform.claude.com/docs/en/api/versioning?sdk=http).

- `"anthropic-beta": optional array of AnthropicBeta`

  This endpoint is in beta: requests must send `managed-agents-2026-04-01` in this header.

  - `string`

  - `"computer-use-2024-10-22"`

  - `"computer-use-2025-01-24"`

  - `"output-128k-2025-02-19"`

  - `"mcp-client-2025-04-04"`

  - `"mcp-client-2025-11-20"`

  - `"dev-full-thinking-2025-05-14"`

  - `"interleaved-thinking-2025-05-14"`

  - `"code-execution-2025-05-22"`

  - `"context-1m-2025-08-07"`

  - `"context-management-2025-06-27"`

  - `"model-context-window-exceeded-2025-08-26"`

  - `"fast-mode-2026-02-01"`

  - `"output-300k-2026-03-24"`

  - `"user-profiles-2026-03-24"`

  - `"user-profiles-2026-08-18"`

  - `"user-profiles-2026-09-04"`

  - `"advisor-tool-2026-03-01"`

  - `"managed-agents-2026-04-01"`

  - `"dreaming-2026-04-21"`

  - `"thinking-token-count-2026-05-13"`

  - `"server-side-fallback-2026-06-01"`

  - `"server-side-fallback-2026-07-01"`

  - `"fallback-credit-2026-06-01"`

  - `"fallback-credit-2026-07-01"`

  - `"agent-memory-2026-07-22"`

  - `"mid-conversation-tool-changes-2026-07-01"`

  - `"compact-2026-01-12"`

  - `"computer-use-2025-11-24"`

  - `"mcp-tunnels-2026-06-22"`

  - `"structured-outputs-2025-11-13"`

  - `"task-budgets-2026-03-13"`

  - `"thinking-display-updates-2026-08-18"`

  - `"mid-conversation-output-config-2026-07-01"`

  - `"thinking-binding-controls-2026-08-01"`

  - `"mid-conversation-system-clear-at-2026-08-21"`

  - `"compact-2026-09-04"`

  - `"inline-tools-2026-09-15"`

  - `"mcp-client-2026-09-15"`

  - `"ce-plugins-2026-09-01"`

  - `"spend-limit-reads-2026-09-26"`

  - `"telemetry-destinations-2026-08-11"`

  - `"webhooks-2026-10-07"`

  - `"admin-user-sign-out-2026-10-08"`

  - `"message-threads-2026-08-12"`

  - `"analytics-usage-cost-2026-08-24"`

  - `"experimental-claude-tag-2026-10-21"`

  - `"admin-ip-allowlist-2026-10-22"`

  - `"ce-claude-code-managed-settings-2026-10-06"`

  - `"ce-connectors-2026-09-16"`

  - `"ce-project-tags-2026-10-09"`

  - `"efs-2026-10-01"`

  - `"google-managed-data-controls-2026-09-01"`

  - `"mcp-client-2026-11-21"`

  - `"platform-efs-attestation-2026-11-05"`

  - `"resumption-2026-10-08"`

  - `"thinking-display-titles-2026-12-01"`

  - `"user-profiles-billing-2026-10-01"`

#### Returns

- `data: array of BetaManagedAgentsBedrockMemoryVersion`

  Memory versions on this page, newest first.

  - `type: "memory_version"`

  - `id: string`

    Unique identifier for this version (a `memver_...` value).

    pattern: ^memver_(local_)?[0-9A-Za-z]{24}$

  - `content: string or null`

    The memory's UTF-8 text content as of this version. `null` when `view=basic`, when `operation` is `deleted`, or when redacted.

  - `content_sha256: string or null`

    Lowercase hex SHA-256 digest of `content` as of this version (64 characters). `null` when `operation` is `deleted` or when redacted.

  - `content_size_bytes: number or null`

    Size of `content` in bytes as of this version. `null` when `operation` is `deleted` or when redacted.

    format: int32

  - `created_at: string`

    When this version was written.

    format: date-time

  - `created_by: BetaManagedAgentsBedrockMemoryActor`

    Who made this change to the memory. Redacting the version doesn't change this field.

    - `BetaManagedAgentsBedrockSessionActor object`

      A write that an agent made through a memory tool.

      - `type: "session_actor"`

      - `session_id: string`

        ID of the session (`sesn_...`).

      - `session_thread_id: string`

        ID of the thread whose agent made the call (`sthr_...`).

        pattern: ^sthr_(local_)?01[1-9A-HJ-NP-Za-km-z]{22}$

      - `tool_use_id: string`

        The `id` of the call's `agent.tool_use` event (`sevt_...`).

        pattern: ^sevt_(local_)?01[1-9A-HJ-NP-Za-km-z]{22}$

    - `BetaManagedAgentsPersonActor object`

      A person who signed in through an identity provider.

      - `type: "person_actor"`

      - `issuer: string`

        The person's identity provider.

        maxLength: 512

      - `subject: string`

        The person's subject at that identity provider.

        maxLength: 1024

    - `BetaManagedAgentsRoleActor object`

      An IAM role.

      - `type: "role_actor"`

      - `arn: string`

        The IAM role's ARN.

        maxLength: 768

      - `role_id: string`

        The IAM role's unique ID.

        maxLength: 128

    - `BetaManagedAgentsIAMUserActor object`

      An IAM user.

      - `type: "iam_user_actor"`

      - `arn: string`

        The IAM user's ARN at the time of the request. Renaming the user changes its ARN and not its ID.

        maxLength: 768

      - `iam_user_id: string`

        The IAM user's unique ID.

        maxLength: 128

    - `BetaManagedAgentsRootUserActor object`

      The root user of an AWS account.

      - `type: "root_user_actor"`

      - `arn: string`

        The root user's ARN.

        maxLength: 768

  - `memory_id: string`

    The ID of the memory that this version belongs to (`mem_...`). It stays valid as a filter after the memory is deleted.

    pattern: ^mem_(local_)?[0-9A-Za-z]{24}$

  - `memory_store_id: string`

    ID of the memory store this version belongs to (a `memstore_...` value).

    pattern: ^memstore_(local_)?[0-9A-Za-z]{24}$

  - `operation: BetaManagedAgentsMemoryVersionOperation`

    The kind of change this version records: `created`, `modified`, or `deleted`.

    - `"created"`

      The memory was created. The first version in any memory's lineage.

    - `"modified"`

      The memory's `content`, `path`, or both were changed via update. Writes the agent makes through the filesystem mount also appear as `modified`.

    - `"deleted"`

      The memory was deleted. The `content`, `content_size_bytes`, and `content_sha256` fields are `null` on this version. The preceding version, while it is retained, records the deleted content's size and hash.

  - `path: string or null`

    The memory's path at the time of this write. `null` when redacted.

  - `redacted_at: string or null`

    When the version was redacted, or `null` if it hasn't been.

    format: date-time

  - `redacted_by: BetaManagedAgentsCallerIdentity or null`

    The caller that redacted this version, or `null` if it has not been redacted. Never a session: no memory tool redacts.

    - `BetaManagedAgentsPersonActor object`

      A person who signed in through an identity provider.

    - `BetaManagedAgentsRoleActor object`

      An IAM role.

    - `BetaManagedAgentsIAMUserActor object`

      An IAM user.

    - `BetaManagedAgentsRootUserActor object`

      The root user of an AWS account.

- `next_page: string or null`

  Opaque cursor for the next page, or `null` if there are no more results.

  pattern: ^page_[A-Za-z0-9_-]+$

#### Example

```bash
curl https://bedrock.$AWS_REGION.amazonaws.com/anthropic/v1/memory_stores/$MEMORY_STORE_ID/memory_versions \
    -H 'anthropic-version: 2026-10-21' \
    -H 'anthropic-beta: managed-agents-2026-04-01' \
    --aws-sigv4 "aws:amz:$AWS_REGION:bedrock" \
    --user "$AWS_ACCESS_KEY_ID:$AWS_SECRET_ACCESS_KEY" \
    -H "x-amz-security-token: $AWS_SESSION_TOKEN"
```

##### Response (200)

```json
{
  "data": [
    {
      "id": "memver_011CZkZBJq5dWxk9fVLNcPht",
      "content": null,
      "content_sha256": "ba7936d94c84d948a2232088f78228f175df6a8353b2d5bc9228eee5794a0024",
      "content_size_bytes": 28,
      "created_at": "2026-03-15T10:00:00Z",
      "created_by": {
        "session_id": "sesn_011CZkZAtmR3yMPDzynEDxu7",
        "session_thread_id": "sthr_011CZkZVWa6oJjw1rgXZpnBt",
        "tool_use_id": "sevt_011CZkZHLu7fYzm1hXNPeRjv",
        "type": "session_actor"
      },
      "memory_id": "mem_011CZkZ9X2dpNyB6YbtxvB6e",
      "memory_store_id": "memstore_01Wf3kQ8tZxB2mVr7HcJ4aNd",
      "operation": "created",
      "path": "/preferences/formatting.md",
      "redacted_at": null,
      "redacted_by": null,
      "type": "memory_version"
    }
  ],
  "next_page": "page_N"
}
```

### Retrieve a Memory Version

**GET** `/anthropic/v1/memory_stores/{memory_store_id}/memory_versions/{memory_version_id}`

Retrieve a Memory Version

#### Path parameters

- `memory_store_id: string`

  The ID of the memory store that holds the version (`memstore_...`).

- `memory_version_id: string`

  The ID of the memory version to retrieve (`memver_...`).

#### Query parameters

- `view: optional BetaManagedAgentsMemoryView`

  Whether a `memory` or `memory_version` in the response includes its `content`. Defaults to `full` on retrieve operations and to `basic` on list, create, and update operations.

  With `full`, list operations return at most 20 items per page.

  - `"basic"`

    Return the object with `content` set to `null`. The `content_size_bytes` and `content_sha256` fields remain populated, so sync clients can diff without fetching content.

  - `"full"`

    Return the object with `content` populated. On list endpoints, `view=full` caps `limit` at 20.

#### Headers

- `"anthropic-version": optional string`

  The version of the Claude API you want to use.

  Read more about versioning and our version history [here](https://platform.claude.com/docs/en/api/versioning?sdk=http).

- `"anthropic-beta": optional array of AnthropicBeta`

  This endpoint is in beta: requests must send `managed-agents-2026-04-01` in this header.

  - `string`

  - `"computer-use-2024-10-22"`

  - `"computer-use-2025-01-24"`

  - `"output-128k-2025-02-19"`

  - `"mcp-client-2025-04-04"`

  - `"mcp-client-2025-11-20"`

  - `"dev-full-thinking-2025-05-14"`

  - `"interleaved-thinking-2025-05-14"`

  - `"code-execution-2025-05-22"`

  - `"context-1m-2025-08-07"`

  - `"context-management-2025-06-27"`

  - `"model-context-window-exceeded-2025-08-26"`

  - `"fast-mode-2026-02-01"`

  - `"output-300k-2026-03-24"`

  - `"user-profiles-2026-03-24"`

  - `"user-profiles-2026-08-18"`

  - `"user-profiles-2026-09-04"`

  - `"advisor-tool-2026-03-01"`

  - `"managed-agents-2026-04-01"`

  - `"dreaming-2026-04-21"`

  - `"thinking-token-count-2026-05-13"`

  - `"server-side-fallback-2026-06-01"`

  - `"server-side-fallback-2026-07-01"`

  - `"fallback-credit-2026-06-01"`

  - `"fallback-credit-2026-07-01"`

  - `"agent-memory-2026-07-22"`

  - `"mid-conversation-tool-changes-2026-07-01"`

  - `"compact-2026-01-12"`

  - `"computer-use-2025-11-24"`

  - `"mcp-tunnels-2026-06-22"`

  - `"structured-outputs-2025-11-13"`

  - `"task-budgets-2026-03-13"`

  - `"thinking-display-updates-2026-08-18"`

  - `"mid-conversation-output-config-2026-07-01"`

  - `"thinking-binding-controls-2026-08-01"`

  - `"mid-conversation-system-clear-at-2026-08-21"`

  - `"compact-2026-09-04"`

  - `"inline-tools-2026-09-15"`

  - `"mcp-client-2026-09-15"`

  - `"ce-plugins-2026-09-01"`

  - `"spend-limit-reads-2026-09-26"`

  - `"telemetry-destinations-2026-08-11"`

  - `"webhooks-2026-10-07"`

  - `"admin-user-sign-out-2026-10-08"`

  - `"message-threads-2026-08-12"`

  - `"analytics-usage-cost-2026-08-24"`

  - `"experimental-claude-tag-2026-10-21"`

  - `"admin-ip-allowlist-2026-10-22"`

  - `"ce-claude-code-managed-settings-2026-10-06"`

  - `"ce-connectors-2026-09-16"`

  - `"ce-project-tags-2026-10-09"`

  - `"efs-2026-10-01"`

  - `"google-managed-data-controls-2026-09-01"`

  - `"mcp-client-2026-11-21"`

  - `"platform-efs-attestation-2026-11-05"`

  - `"resumption-2026-10-08"`

  - `"thinking-display-titles-2026-12-01"`

  - `"user-profiles-billing-2026-10-01"`

#### Returns

- `BetaManagedAgentsBedrockMemoryVersion object`

  One entry in a memory's history on Amazon Bedrock, recording a single change and who made it.

  Every change to a memory adds one version, whether it came through the API or through a memory tool. Retrieving a redacted version succeeds, with `content`, `path`, `content_size_bytes`, and `content_sha256` set to `null`. Check `redacted_at` to find out whether a version was redacted.

  - `type: "memory_version"`

  - `id: string`

    Unique identifier for this version (a `memver_...` value).

    pattern: ^memver_(local_)?[0-9A-Za-z]{24}$

  - `content: string or null`

    The memory's UTF-8 text content as of this version. `null` when `view=basic`, when `operation` is `deleted`, or when redacted.

  - `content_sha256: string or null`

    Lowercase hex SHA-256 digest of `content` as of this version (64 characters). `null` when `operation` is `deleted` or when redacted.

  - `content_size_bytes: number or null`

    Size of `content` in bytes as of this version. `null` when `operation` is `deleted` or when redacted.

    format: int32

  - `created_at: string`

    When this version was written.

    format: date-time

  - `created_by: BetaManagedAgentsBedrockMemoryActor`

    Who made this change to the memory. Redacting the version doesn't change this field.

    - `BetaManagedAgentsBedrockSessionActor object`

      A write that an agent made through a memory tool.

      - `type: "session_actor"`

      - `session_id: string`

        ID of the session (`sesn_...`).

      - `session_thread_id: string`

        ID of the thread whose agent made the call (`sthr_...`).

        pattern: ^sthr_(local_)?01[1-9A-HJ-NP-Za-km-z]{22}$

      - `tool_use_id: string`

        The `id` of the call's `agent.tool_use` event (`sevt_...`).

        pattern: ^sevt_(local_)?01[1-9A-HJ-NP-Za-km-z]{22}$

    - `BetaManagedAgentsPersonActor object`

      A person who signed in through an identity provider.

      - `type: "person_actor"`

      - `issuer: string`

        The person's identity provider.

        maxLength: 512

      - `subject: string`

        The person's subject at that identity provider.

        maxLength: 1024

    - `BetaManagedAgentsRoleActor object`

      An IAM role.

      - `type: "role_actor"`

      - `arn: string`

        The IAM role's ARN.

        maxLength: 768

      - `role_id: string`

        The IAM role's unique ID.

        maxLength: 128

    - `BetaManagedAgentsIAMUserActor object`

      An IAM user.

      - `type: "iam_user_actor"`

      - `arn: string`

        The IAM user's ARN at the time of the request. Renaming the user changes its ARN and not its ID.

        maxLength: 768

      - `iam_user_id: string`

        The IAM user's unique ID.

        maxLength: 128

    - `BetaManagedAgentsRootUserActor object`

      The root user of an AWS account.

      - `type: "root_user_actor"`

      - `arn: string`

        The root user's ARN.

        maxLength: 768

  - `memory_id: string`

    The ID of the memory that this version belongs to (`mem_...`). It stays valid as a filter after the memory is deleted.

    pattern: ^mem_(local_)?[0-9A-Za-z]{24}$

  - `memory_store_id: string`

    ID of the memory store this version belongs to (a `memstore_...` value).

    pattern: ^memstore_(local_)?[0-9A-Za-z]{24}$

  - `operation: BetaManagedAgentsMemoryVersionOperation`

    The kind of change this version records: `created`, `modified`, or `deleted`.

    - `"created"`

      The memory was created. The first version in any memory's lineage.

    - `"modified"`

      The memory's `content`, `path`, or both were changed via update. Writes the agent makes through the filesystem mount also appear as `modified`.

    - `"deleted"`

      The memory was deleted. The `content`, `content_size_bytes`, and `content_sha256` fields are `null` on this version. The preceding version, while it is retained, records the deleted content's size and hash.

  - `path: string or null`

    The memory's path at the time of this write. `null` when redacted.

  - `redacted_at: string or null`

    When the version was redacted, or `null` if it hasn't been.

    format: date-time

  - `redacted_by: BetaManagedAgentsCallerIdentity or null`

    The caller that redacted this version, or `null` if it has not been redacted. Never a session: no memory tool redacts.

    - `BetaManagedAgentsPersonActor object`

      A person who signed in through an identity provider.

    - `BetaManagedAgentsRoleActor object`

      An IAM role.

    - `BetaManagedAgentsIAMUserActor object`

      An IAM user.

    - `BetaManagedAgentsRootUserActor object`

      The root user of an AWS account.

#### Example

```bash
curl https://bedrock.$AWS_REGION.amazonaws.com/anthropic/v1/memory_stores/$MEMORY_STORE_ID/memory_versions/$MEMORY_VERSION_ID \
    -H 'anthropic-version: 2026-10-21' \
    -H 'anthropic-beta: managed-agents-2026-04-01' \
    --aws-sigv4 "aws:amz:$AWS_REGION:bedrock" \
    --user "$AWS_ACCESS_KEY_ID:$AWS_SECRET_ACCESS_KEY" \
    -H "x-amz-security-token: $AWS_SESSION_TOKEN"
```

##### Response (200)

```json
{
  "id": "memver_011CZkZBJq5dWxk9fVLNcPht",
  "content": null,
  "content_sha256": "ba7936d94c84d948a2232088f78228f175df6a8353b2d5bc9228eee5794a0024",
  "content_size_bytes": 28,
  "created_at": "2026-03-15T10:00:00Z",
  "created_by": {
    "session_id": "sesn_011CZkZAtmR3yMPDzynEDxu7",
    "session_thread_id": "sthr_011CZkZVWa6oJjw1rgXZpnBt",
    "tool_use_id": "sevt_011CZkZHLu7fYzm1hXNPeRjv",
    "type": "session_actor"
  },
  "memory_id": "mem_011CZkZ9X2dpNyB6YbtxvB6e",
  "memory_store_id": "memstore_01Wf3kQ8tZxB2mVr7HcJ4aNd",
  "operation": "created",
  "path": "/preferences/formatting.md",
  "redacted_at": null,
  "redacted_by": null,
  "type": "memory_version"
}
```

### Redact a Memory Version

**POST** `/anthropic/v1/memory_stores/{memory_store_id}/memory_versions/{memory_version_id}/redact`

Redact a Memory Version

#### Path parameters

- `memory_store_id: string`

  The ID of the memory store that holds the version (`memstore_...`).

- `memory_version_id: string`

  The ID of the memory version to redact (`memver_...`).

#### Headers

- `"anthropic-version": optional string`

  The version of the Claude API you want to use.

  Read more about versioning and our version history [here](https://platform.claude.com/docs/en/api/versioning?sdk=http).

- `"anthropic-beta": optional array of AnthropicBeta`

  This endpoint is in beta: requests must send `managed-agents-2026-04-01` in this header.

  - `string`

  - `"computer-use-2024-10-22"`

  - `"computer-use-2025-01-24"`

  - `"output-128k-2025-02-19"`

  - `"mcp-client-2025-04-04"`

  - `"mcp-client-2025-11-20"`

  - `"dev-full-thinking-2025-05-14"`

  - `"interleaved-thinking-2025-05-14"`

  - `"code-execution-2025-05-22"`

  - `"context-1m-2025-08-07"`

  - `"context-management-2025-06-27"`

  - `"model-context-window-exceeded-2025-08-26"`

  - `"fast-mode-2026-02-01"`

  - `"output-300k-2026-03-24"`

  - `"user-profiles-2026-03-24"`

  - `"user-profiles-2026-08-18"`

  - `"user-profiles-2026-09-04"`

  - `"advisor-tool-2026-03-01"`

  - `"managed-agents-2026-04-01"`

  - `"dreaming-2026-04-21"`

  - `"thinking-token-count-2026-05-13"`

  - `"server-side-fallback-2026-06-01"`

  - `"server-side-fallback-2026-07-01"`

  - `"fallback-credit-2026-06-01"`

  - `"fallback-credit-2026-07-01"`

  - `"agent-memory-2026-07-22"`

  - `"mid-conversation-tool-changes-2026-07-01"`

  - `"compact-2026-01-12"`

  - `"computer-use-2025-11-24"`

  - `"mcp-tunnels-2026-06-22"`

  - `"structured-outputs-2025-11-13"`

  - `"task-budgets-2026-03-13"`

  - `"thinking-display-updates-2026-08-18"`

  - `"mid-conversation-output-config-2026-07-01"`

  - `"thinking-binding-controls-2026-08-01"`

  - `"mid-conversation-system-clear-at-2026-08-21"`

  - `"compact-2026-09-04"`

  - `"inline-tools-2026-09-15"`

  - `"mcp-client-2026-09-15"`

  - `"ce-plugins-2026-09-01"`

  - `"spend-limit-reads-2026-09-26"`

  - `"telemetry-destinations-2026-08-11"`

  - `"webhooks-2026-10-07"`

  - `"admin-user-sign-out-2026-10-08"`

  - `"message-threads-2026-08-12"`

  - `"analytics-usage-cost-2026-08-24"`

  - `"experimental-claude-tag-2026-10-21"`

  - `"admin-ip-allowlist-2026-10-22"`

  - `"ce-claude-code-managed-settings-2026-10-06"`

  - `"ce-connectors-2026-09-16"`

  - `"ce-project-tags-2026-10-09"`

  - `"efs-2026-10-01"`

  - `"google-managed-data-controls-2026-09-01"`

  - `"mcp-client-2026-11-21"`

  - `"platform-efs-attestation-2026-11-05"`

  - `"resumption-2026-10-08"`

  - `"thinking-display-titles-2026-12-01"`

  - `"user-profiles-billing-2026-10-01"`

#### Returns

- `BetaManagedAgentsBedrockMemoryVersion object`

  One entry in a memory's history on Amazon Bedrock, recording a single change and who made it.

  Every change to a memory adds one version, whether it came through the API or through a memory tool. Retrieving a redacted version succeeds, with `content`, `path`, `content_size_bytes`, and `content_sha256` set to `null`. Check `redacted_at` to find out whether a version was redacted.

  - `type: "memory_version"`

  - `id: string`

    Unique identifier for this version (a `memver_...` value).

    pattern: ^memver_(local_)?[0-9A-Za-z]{24}$

  - `content: string or null`

    The memory's UTF-8 text content as of this version. `null` when `view=basic`, when `operation` is `deleted`, or when redacted.

  - `content_sha256: string or null`

    Lowercase hex SHA-256 digest of `content` as of this version (64 characters). `null` when `operation` is `deleted` or when redacted.

  - `content_size_bytes: number or null`

    Size of `content` in bytes as of this version. `null` when `operation` is `deleted` or when redacted.

    format: int32

  - `created_at: string`

    When this version was written.

    format: date-time

  - `created_by: BetaManagedAgentsBedrockMemoryActor`

    Who made this change to the memory. Redacting the version doesn't change this field.

    - `BetaManagedAgentsBedrockSessionActor object`

      A write that an agent made through a memory tool.

      - `type: "session_actor"`

      - `session_id: string`

        ID of the session (`sesn_...`).

      - `session_thread_id: string`

        ID of the thread whose agent made the call (`sthr_...`).

        pattern: ^sthr_(local_)?01[1-9A-HJ-NP-Za-km-z]{22}$

      - `tool_use_id: string`

        The `id` of the call's `agent.tool_use` event (`sevt_...`).

        pattern: ^sevt_(local_)?01[1-9A-HJ-NP-Za-km-z]{22}$

    - `BetaManagedAgentsPersonActor object`

      A person who signed in through an identity provider.

      - `type: "person_actor"`

      - `issuer: string`

        The person's identity provider.

        maxLength: 512

      - `subject: string`

        The person's subject at that identity provider.

        maxLength: 1024

    - `BetaManagedAgentsRoleActor object`

      An IAM role.

      - `type: "role_actor"`

      - `arn: string`

        The IAM role's ARN.

        maxLength: 768

      - `role_id: string`

        The IAM role's unique ID.

        maxLength: 128

    - `BetaManagedAgentsIAMUserActor object`

      An IAM user.

      - `type: "iam_user_actor"`

      - `arn: string`

        The IAM user's ARN at the time of the request. Renaming the user changes its ARN and not its ID.

        maxLength: 768

      - `iam_user_id: string`

        The IAM user's unique ID.

        maxLength: 128

    - `BetaManagedAgentsRootUserActor object`

      The root user of an AWS account.

      - `type: "root_user_actor"`

      - `arn: string`

        The root user's ARN.

        maxLength: 768

  - `memory_id: string`

    The ID of the memory that this version belongs to (`mem_...`). It stays valid as a filter after the memory is deleted.

    pattern: ^mem_(local_)?[0-9A-Za-z]{24}$

  - `memory_store_id: string`

    ID of the memory store this version belongs to (a `memstore_...` value).

    pattern: ^memstore_(local_)?[0-9A-Za-z]{24}$

  - `operation: BetaManagedAgentsMemoryVersionOperation`

    The kind of change this version records: `created`, `modified`, or `deleted`.

    - `"created"`

      The memory was created. The first version in any memory's lineage.

    - `"modified"`

      The memory's `content`, `path`, or both were changed via update. Writes the agent makes through the filesystem mount also appear as `modified`.

    - `"deleted"`

      The memory was deleted. The `content`, `content_size_bytes`, and `content_sha256` fields are `null` on this version. The preceding version, while it is retained, records the deleted content's size and hash.

  - `path: string or null`

    The memory's path at the time of this write. `null` when redacted.

  - `redacted_at: string or null`

    When the version was redacted, or `null` if it hasn't been.

    format: date-time

  - `redacted_by: BetaManagedAgentsCallerIdentity or null`

    The caller that redacted this version, or `null` if it has not been redacted. Never a session: no memory tool redacts.

    - `BetaManagedAgentsPersonActor object`

      A person who signed in through an identity provider.

    - `BetaManagedAgentsRoleActor object`

      An IAM role.

    - `BetaManagedAgentsIAMUserActor object`

      An IAM user.

    - `BetaManagedAgentsRootUserActor object`

      The root user of an AWS account.

#### Example

```bash
curl https://bedrock.$AWS_REGION.amazonaws.com/anthropic/v1/memory_stores/$MEMORY_STORE_ID/memory_versions/$MEMORY_VERSION_ID/redact \
    -X POST \
    -H 'anthropic-version: 2026-10-21' \
    -H 'anthropic-beta: managed-agents-2026-04-01' \
    --aws-sigv4 "aws:amz:$AWS_REGION:bedrock" \
    --user "$AWS_ACCESS_KEY_ID:$AWS_SECRET_ACCESS_KEY" \
    -H "x-amz-security-token: $AWS_SESSION_TOKEN"
```

##### Response (200)

```json
{
  "id": "memver_011CZkZBJq5dWxk9fVLNcPht",
  "content": null,
  "content_sha256": "ba7936d94c84d948a2232088f78228f175df6a8353b2d5bc9228eee5794a0024",
  "content_size_bytes": 28,
  "created_at": "2026-03-15T10:00:00Z",
  "created_by": {
    "session_id": "sesn_011CZkZAtmR3yMPDzynEDxu7",
    "session_thread_id": "sthr_011CZkZVWa6oJjw1rgXZpnBt",
    "tool_use_id": "sevt_011CZkZHLu7fYzm1hXNPeRjv",
    "type": "session_actor"
  },
  "memory_id": "mem_011CZkZ9X2dpNyB6YbtxvB6e",
  "memory_store_id": "memstore_01Wf3kQ8tZxB2mVr7HcJ4aNd",
  "operation": "created",
  "path": "/preferences/formatting.md",
  "redacted_at": null,
  "redacted_by": null,
  "type": "memory_version"
}
```