---
title: Memory Stores
url: https://platform.claude.com/docs/en/api/beta/memory_stores
---

# Memory Stores

See the [Amazon Bedrock version](/docs/en/api/http/beta/bedrock/memory_stores.md) of this page.

## Create a Memory Store

**POST** `/v1/memory_stores`

Create a Memory Store

### Headers

- `"anthropic-version": optional string`

  The version of the Claude API you want to use.

  Read more about versioning and our version history [here](https://platform.claude.com/docs/en/api/versioning?sdk=http).

- `"anthropic-beta": optional array of AnthropicBeta`

  This endpoint is in beta: requests must send `agent-memory-2026-07-22` or `managed-agents-2026-04-01` in this header.

  - `string`

  - `"computer-use-2024-10-22"`

  - `"computer-use-2025-01-24"`

  - `"output-128k-2025-02-19"`

  - `"mcp-client-2025-04-04"`

  - `"mcp-client-2025-11-20"`

  - `"dev-full-thinking-2025-05-14"`

  - `"interleaved-thinking-2025-05-14"`

  - `"code-execution-2025-05-22"`

  - `"context-1m-2025-08-07"`

  - `"context-management-2025-06-27"`

  - `"model-context-window-exceeded-2025-08-26"`

  - `"fast-mode-2026-02-01"`

  - `"output-300k-2026-03-24"`

  - `"user-profiles-2026-03-24"`

  - `"user-profiles-2026-08-18"`

  - `"user-profiles-2026-09-04"`

  - `"advisor-tool-2026-03-01"`

  - `"managed-agents-2026-04-01"`

  - `"dreaming-2026-04-21"`

  - `"thinking-token-count-2026-05-13"`

  - `"server-side-fallback-2026-06-01"`

  - `"server-side-fallback-2026-07-01"`

  - `"fallback-credit-2026-06-01"`

  - `"fallback-credit-2026-07-01"`

  - `"agent-memory-2026-07-22"`

  - `"mid-conversation-tool-changes-2026-07-01"`

  - `"compact-2026-01-12"`

  - `"computer-use-2025-11-24"`

  - `"mcp-tunnels-2026-06-22"`

  - `"structured-outputs-2025-11-13"`

  - `"task-budgets-2026-03-13"`

  - `"thinking-display-updates-2026-08-18"`

  - `"mid-conversation-output-config-2026-07-01"`

  - `"thinking-binding-controls-2026-08-01"`

  - `"mid-conversation-system-clear-at-2026-08-21"`

  - `"compact-2026-09-04"`

  - `"inline-tools-2026-09-15"`

  - `"mcp-client-2026-09-15"`

  - `"ce-plugins-2026-09-01"`

  - `"spend-limit-reads-2026-09-26"`

  - `"telemetry-destinations-2026-08-11"`

  - `"webhooks-2026-10-07"`

  - `"admin-user-sign-out-2026-10-08"`

  - `"message-threads-2026-08-12"`

  - `"analytics-usage-cost-2026-08-24"`

  - `"experimental-claude-tag-2026-10-21"`

  - `"admin-ip-allowlist-2026-10-22"`

  - `"ce-claude-code-managed-settings-2026-10-06"`

  - `"ce-connectors-2026-09-16"`

  - `"ce-project-tags-2026-10-09"`

  - `"efs-2026-10-01"`

  - `"google-managed-data-controls-2026-09-01"`

  - `"mcp-client-2026-11-21"`

  - `"platform-efs-attestation-2026-11-05"`

  - `"resumption-2026-10-08"`

  - `"thinking-display-titles-2026-12-01"`

  - `"user-profiles-billing-2026-10-01"`

- `"anthropic-workspace-id": optional string`

  Optional header to select the Workspace for this request. The value is a Workspace ID (for example, `wrkspc_011CZkZaBF1tNoB5wlCeusgy`).

  Only needed for credentials that can act on more than one Workspace. A credential that belongs to a specific Workspace may omit it; if sent, it must match that Workspace.

### Body parameters

- `name: string`

  The name of the memory store, 1 to 255 characters long, without control characters. Names don't have to be unique in a workspace.

  In a session, the store's directory under `/mnt/memory/` is based on this name. The name is lowercased and every run of characters other than ASCII letters and digits becomes one hyphen. The session's memory store resource gives the exact path in `mount_path`.

  See the [memory guide](https://platform.claude.com/docs/en/managed-agents/memory?sdk=http#how-the-agent-accesses-memory) to learn more about how agents access memory stores.

  minLength: 1, maxLength: 255

- `description: optional string`

  Free-text description of what the store contains, up to 1,024 characters. Included in the agent's system prompt when the store is attached, so word it to be useful to the agent.

  maxLength: 1024

- `metadata: optional map[string]`

  Key-value pairs for your own use, such as the end user that the store belongs to. The agent doesn't see them.

  A store has at most 16 pairs. Keys are 1 to 64 characters long and values at most 512 characters.

### Returns

- `BetaManagedAgentsMemoryStore object`

  A `memory_store`: a named container for agent memories, scoped to a workspace. Attach a store to a session via `resources[]` to mount it as a directory the agent can read and write.

  - `type: "memory_store"`

  - `id: string`

    The unique ID of the memory store (`memstore_...`). Use it to attach the store to a session.

  - `archived_at: string or null`

    When the memory store was archived, in RFC 3339, or `null` if it hasn't been.

    Archiving can't be undone. An archived store can't be attached to new sessions. You can't create or update its memories or update the store. You can still read and delete its memories, redact their versions, and delete the store.

    See the [memory guide](https://platform.claude.com/docs/en/managed-agents/memory?sdk=http#archive-a-store) to learn more about archiving.

    format: date-time

  - `created_at: string`

    When the memory store was created, in RFC 3339.

    format: date-time

  - `description: string`

    Free-text description of what the store contains, up to 1,024 characters. Included in the agent's system prompt when the store is attached, so word it to be useful to the agent. Empty string when unset.

  - `metadata: map[string]`

    Key-value pairs for your own use, such as the end user that the store belongs to.

    A store has at most 16 pairs. Keys are 1 to 64 characters long and values at most 512 characters. You can't filter lists by metadata.

  - `name: string`

    Human-readable name for the store. 1–255 characters. The store's mount-path slug under `/mnt/memory/` is derived from this name.

  - `updated_at: string`

    When the memory store was last changed, in RFC 3339.

    Changing its `name`, `description`, or `metadata` updates it. Archiving the store does too. Changes to the store's memories don't.

    format: date-time

### Example

```bash
curl https://api.anthropic.com/v1/memory_stores \
    -H 'Content-Type: application/json' \
    -H 'anthropic-version: 2026-10-21' \
    -H 'anthropic-beta: agent-memory-2026-07-22' \
    -H "Authorization: Bearer $ANTHROPIC_API_KEY" \
    -d '{
          "name": "x"
        }'
```

#### Response (200)

```json
{
  "id": "id",
  "archived_at": "2019-12-27T18:11:19.117Z",
  "created_at": "2019-12-27T18:11:19.117Z",
  "description": "description",
  "metadata": {
    "foo": "string"
  },
  "name": "name",
  "type": "memory_store",
  "updated_at": "2019-12-27T18:11:19.117Z"
}
```

### Example (Claude Platform on AWS)

```bash
curl https://aws-external-anthropic.$AWS_REGION.api.aws/v1/memory_stores \
    -H 'Content-Type: application/json' \
    -H 'anthropic-version: 2026-10-21' \
    -H 'anthropic-beta: agent-memory-2026-07-22' \
    --aws-sigv4 "aws:amz:$AWS_REGION:aws-external-anthropic" \
    --user "$AWS_ACCESS_KEY_ID:$AWS_SECRET_ACCESS_KEY" \
    -H "x-amz-security-token: $AWS_SESSION_TOKEN" \
    -H "anthropic-workspace-id: $ANTHROPIC_AWS_WORKSPACE_ID" \
    -d '{
          "name": "x"
        }'
```

### Example (Google Cloud, Anthropic managed)

```bash
curl https://claude.googleapis.com/v1/projects/$ANTHROPIC_GOOGLE_CLOUD_PROJECT/locations/global/workspaces/$ANTHROPIC_GOOGLE_CLOUD_WORKSPACE_ID/invoke/v1/memory_stores \
    -H 'Content-Type: application/json' \
    -H 'anthropic-version: 2026-10-21' \
    -H 'anthropic-beta: agent-memory-2026-07-22' \
    -H "Authorization: Bearer $(gcloud auth application-default print-access-token)" \
    -d '{
          "name": "x"
        }'
```

## List Memory Stores

**GET** `/v1/memory_stores`

List Memory Stores

### Query parameters

- `"created_at[gte]": optional string`

  Return only memory stores created at or after this time (inclusive).

  format: date-time

- `"created_at[lte]": optional string`

  Return only memory stores created at or before this time (inclusive).

  format: date-time

- `include_archived: optional boolean`

  When `true`, archived stores are included in the results. Defaults to `false` (archived stores are excluded).

- `limit: optional number`

  Maximum number of stores to return per page. Must be between 1 and 100. Defaults to 20 when omitted.

  format: int32, maximum: 100

- `page: optional string`

  The `next_page` value from a previous response, to get the next page. Omit it to get the first page.

### Headers

- `"anthropic-version": optional string`

  The version of the Claude API you want to use.

  Read more about versioning and our version history [here](https://platform.claude.com/docs/en/api/versioning?sdk=http).

- `"anthropic-beta": optional array of AnthropicBeta`

  This endpoint is in beta: requests must send `agent-memory-2026-07-22` or `managed-agents-2026-04-01` in this header.

  - `string`

  - `"computer-use-2024-10-22"`

  - `"computer-use-2025-01-24"`

  - `"output-128k-2025-02-19"`

  - `"mcp-client-2025-04-04"`

  - `"mcp-client-2025-11-20"`

  - `"dev-full-thinking-2025-05-14"`

  - `"interleaved-thinking-2025-05-14"`

  - `"code-execution-2025-05-22"`

  - `"context-1m-2025-08-07"`

  - `"context-management-2025-06-27"`

  - `"model-context-window-exceeded-2025-08-26"`

  - `"fast-mode-2026-02-01"`

  - `"output-300k-2026-03-24"`

  - `"user-profiles-2026-03-24"`

  - `"user-profiles-2026-08-18"`

  - `"user-profiles-2026-09-04"`

  - `"advisor-tool-2026-03-01"`

  - `"managed-agents-2026-04-01"`

  - `"dreaming-2026-04-21"`

  - `"thinking-token-count-2026-05-13"`

  - `"server-side-fallback-2026-06-01"`

  - `"server-side-fallback-2026-07-01"`

  - `"fallback-credit-2026-06-01"`

  - `"fallback-credit-2026-07-01"`

  - `"agent-memory-2026-07-22"`

  - `"mid-conversation-tool-changes-2026-07-01"`

  - `"compact-2026-01-12"`

  - `"computer-use-2025-11-24"`

  - `"mcp-tunnels-2026-06-22"`

  - `"structured-outputs-2025-11-13"`

  - `"task-budgets-2026-03-13"`

  - `"thinking-display-updates-2026-08-18"`

  - `"mid-conversation-output-config-2026-07-01"`

  - `"thinking-binding-controls-2026-08-01"`

  - `"mid-conversation-system-clear-at-2026-08-21"`

  - `"compact-2026-09-04"`

  - `"inline-tools-2026-09-15"`

  - `"mcp-client-2026-09-15"`

  - `"ce-plugins-2026-09-01"`

  - `"spend-limit-reads-2026-09-26"`

  - `"telemetry-destinations-2026-08-11"`

  - `"webhooks-2026-10-07"`

  - `"admin-user-sign-out-2026-10-08"`

  - `"message-threads-2026-08-12"`

  - `"analytics-usage-cost-2026-08-24"`

  - `"experimental-claude-tag-2026-10-21"`

  - `"admin-ip-allowlist-2026-10-22"`

  - `"ce-claude-code-managed-settings-2026-10-06"`

  - `"ce-connectors-2026-09-16"`

  - `"ce-project-tags-2026-10-09"`

  - `"efs-2026-10-01"`

  - `"google-managed-data-controls-2026-09-01"`

  - `"mcp-client-2026-11-21"`

  - `"platform-efs-attestation-2026-11-05"`

  - `"resumption-2026-10-08"`

  - `"thinking-display-titles-2026-12-01"`

  - `"user-profiles-billing-2026-10-01"`

- `"anthropic-workspace-id": optional string`

  Optional header to select the Workspace for this request. The value is a Workspace ID (for example, `wrkspc_011CZkZaBF1tNoB5wlCeusgy`).

  Only needed for credentials that can act on more than one Workspace. A credential that belongs to a specific Workspace may omit it; if sent, it must match that Workspace.

### Returns

- `data: optional array of BetaManagedAgentsMemoryStore`

  Memory stores on this page, newest first. Empty when there are no stores matching the filters.

  - `type: "memory_store"`

  - `id: string`

    The unique ID of the memory store (`memstore_...`). Use it to attach the store to a session.

  - `archived_at: string or null`

    When the memory store was archived, in RFC 3339, or `null` if it hasn't been.

    Archiving can't be undone. An archived store can't be attached to new sessions. You can't create or update its memories or update the store. You can still read and delete its memories, redact their versions, and delete the store.

    See the [memory guide](https://platform.claude.com/docs/en/managed-agents/memory?sdk=http#archive-a-store) to learn more about archiving.

    format: date-time

  - `created_at: string`

    When the memory store was created, in RFC 3339.

    format: date-time

  - `description: string`

    Free-text description of what the store contains, up to 1,024 characters. Included in the agent's system prompt when the store is attached, so word it to be useful to the agent. Empty string when unset.

  - `metadata: map[string]`

    Key-value pairs for your own use, such as the end user that the store belongs to.

    A store has at most 16 pairs. Keys are 1 to 64 characters long and values at most 512 characters. You can't filter lists by metadata.

  - `name: string`

    Human-readable name for the store. 1–255 characters. The store's mount-path slug under `/mnt/memory/` is derived from this name.

  - `updated_at: string`

    When the memory store was last changed, in RFC 3339.

    Changing its `name`, `description`, or `metadata` updates it. Archiving the store does too. Changes to the store's memories don't.

    format: date-time

- `next_page: optional string or null`

  The value to pass as `page` to get the next page, or `null` if there are no more results.

### Example

```bash
curl https://api.anthropic.com/v1/memory_stores \
    -H 'anthropic-version: 2026-10-21' \
    -H 'anthropic-beta: agent-memory-2026-07-22' \
    -H "Authorization: Bearer $ANTHROPIC_API_KEY"
```

#### Response (200)

```json
{
  "data": [
    {
      "id": "memstore_01Wf3kQ8tZxB2mVr7HcJ4aNd",
      "archived_at": null,
      "created_at": "2026-03-15T10:00:00Z",
      "description": "Per-user preferences and project context.",
      "metadata": {},
      "name": "User Preferences",
      "type": "memory_store",
      "updated_at": "2026-03-15T10:00:00Z"
    }
  ],
  "next_page": "page_MjAyNS0wNS0xNFQwMDowMDowMFo="
}
```

### Example (Claude Platform on AWS)

```bash
curl https://aws-external-anthropic.$AWS_REGION.api.aws/v1/memory_stores \
    -H 'anthropic-version: 2026-10-21' \
    -H 'anthropic-beta: agent-memory-2026-07-22' \
    --aws-sigv4 "aws:amz:$AWS_REGION:aws-external-anthropic" \
    --user "$AWS_ACCESS_KEY_ID:$AWS_SECRET_ACCESS_KEY" \
    -H "x-amz-security-token: $AWS_SESSION_TOKEN" \
    -H "anthropic-workspace-id: $ANTHROPIC_AWS_WORKSPACE_ID"
```

### Example (Google Cloud, Anthropic managed)

```bash
curl https://claude.googleapis.com/v1/projects/$ANTHROPIC_GOOGLE_CLOUD_PROJECT/locations/global/workspaces/$ANTHROPIC_GOOGLE_CLOUD_WORKSPACE_ID/invoke/v1/memory_stores \
    -H 'anthropic-version: 2026-10-21' \
    -H 'anthropic-beta: agent-memory-2026-07-22' \
    -H "Authorization: Bearer $(gcloud auth application-default print-access-token)"
```

## Retrieve a Memory Store

**GET** `/v1/memory_stores/{memory_store_id}`

Retrieve a Memory Store

### Path parameters

- `memory_store_id: string`

  The ID of the memory store to retrieve (`memstore_...`).

### Headers

- `"anthropic-version": optional string`

  The version of the Claude API you want to use.

  Read more about versioning and our version history [here](https://platform.claude.com/docs/en/api/versioning?sdk=http).

- `"anthropic-beta": optional array of AnthropicBeta`

  This endpoint is in beta: requests must send `agent-memory-2026-07-22` or `managed-agents-2026-04-01` in this header.

  - `string`

  - `"computer-use-2024-10-22"`

  - `"computer-use-2025-01-24"`

  - `"output-128k-2025-02-19"`

  - `"mcp-client-2025-04-04"`

  - `"mcp-client-2025-11-20"`

  - `"dev-full-thinking-2025-05-14"`

  - `"interleaved-thinking-2025-05-14"`

  - `"code-execution-2025-05-22"`

  - `"context-1m-2025-08-07"`

  - `"context-management-2025-06-27"`

  - `"model-context-window-exceeded-2025-08-26"`

  - `"fast-mode-2026-02-01"`

  - `"output-300k-2026-03-24"`

  - `"user-profiles-2026-03-24"`

  - `"user-profiles-2026-08-18"`

  - `"user-profiles-2026-09-04"`

  - `"advisor-tool-2026-03-01"`

  - `"managed-agents-2026-04-01"`

  - `"dreaming-2026-04-21"`

  - `"thinking-token-count-2026-05-13"`

  - `"server-side-fallback-2026-06-01"`

  - `"server-side-fallback-2026-07-01"`

  - `"fallback-credit-2026-06-01"`

  - `"fallback-credit-2026-07-01"`

  - `"agent-memory-2026-07-22"`

  - `"mid-conversation-tool-changes-2026-07-01"`

  - `"compact-2026-01-12"`

  - `"computer-use-2025-11-24"`

  - `"mcp-tunnels-2026-06-22"`

  - `"structured-outputs-2025-11-13"`

  - `"task-budgets-2026-03-13"`

  - `"thinking-display-updates-2026-08-18"`

  - `"mid-conversation-output-config-2026-07-01"`

  - `"thinking-binding-controls-2026-08-01"`

  - `"mid-conversation-system-clear-at-2026-08-21"`

  - `"compact-2026-09-04"`

  - `"inline-tools-2026-09-15"`

  - `"mcp-client-2026-09-15"`

  - `"ce-plugins-2026-09-01"`

  - `"spend-limit-reads-2026-09-26"`

  - `"telemetry-destinations-2026-08-11"`

  - `"webhooks-2026-10-07"`

  - `"admin-user-sign-out-2026-10-08"`

  - `"message-threads-2026-08-12"`

  - `"analytics-usage-cost-2026-08-24"`

  - `"experimental-claude-tag-2026-10-21"`

  - `"admin-ip-allowlist-2026-10-22"`

  - `"ce-claude-code-managed-settings-2026-10-06"`

  - `"ce-connectors-2026-09-16"`

  - `"ce-project-tags-2026-10-09"`

  - `"efs-2026-10-01"`

  - `"google-managed-data-controls-2026-09-01"`

  - `"mcp-client-2026-11-21"`

  - `"platform-efs-attestation-2026-11-05"`

  - `"resumption-2026-10-08"`

  - `"thinking-display-titles-2026-12-01"`

  - `"user-profiles-billing-2026-10-01"`

- `"anthropic-workspace-id": optional string`

  Optional header to select the Workspace for this request. The value is a Workspace ID (for example, `wrkspc_011CZkZaBF1tNoB5wlCeusgy`).

  Only needed for credentials that can act on more than one Workspace. A credential that belongs to a specific Workspace may omit it; if sent, it must match that Workspace.

### Returns

- `BetaManagedAgentsMemoryStore object`

  A `memory_store`: a named container for agent memories, scoped to a workspace. Attach a store to a session via `resources[]` to mount it as a directory the agent can read and write.

  - `type: "memory_store"`

  - `id: string`

    The unique ID of the memory store (`memstore_...`). Use it to attach the store to a session.

  - `archived_at: string or null`

    When the memory store was archived, in RFC 3339, or `null` if it hasn't been.

    Archiving can't be undone. An archived store can't be attached to new sessions. You can't create or update its memories or update the store. You can still read and delete its memories, redact their versions, and delete the store.

    See the [memory guide](https://platform.claude.com/docs/en/managed-agents/memory?sdk=http#archive-a-store) to learn more about archiving.

    format: date-time

  - `created_at: string`

    When the memory store was created, in RFC 3339.

    format: date-time

  - `description: string`

    Free-text description of what the store contains, up to 1,024 characters. Included in the agent's system prompt when the store is attached, so word it to be useful to the agent. Empty string when unset.

  - `metadata: map[string]`

    Key-value pairs for your own use, such as the end user that the store belongs to.

    A store has at most 16 pairs. Keys are 1 to 64 characters long and values at most 512 characters. You can't filter lists by metadata.

  - `name: string`

    Human-readable name for the store. 1–255 characters. The store's mount-path slug under `/mnt/memory/` is derived from this name.

  - `updated_at: string`

    When the memory store was last changed, in RFC 3339.

    Changing its `name`, `description`, or `metadata` updates it. Archiving the store does too. Changes to the store's memories don't.

    format: date-time

### Example

```bash
curl https://api.anthropic.com/v1/memory_stores/$MEMORY_STORE_ID \
    -H 'anthropic-version: 2026-10-21' \
    -H 'anthropic-beta: agent-memory-2026-07-22' \
    -H "Authorization: Bearer $ANTHROPIC_API_KEY"
```

#### Response (200)

```json
{
  "id": "id",
  "archived_at": "2019-12-27T18:11:19.117Z",
  "created_at": "2019-12-27T18:11:19.117Z",
  "description": "description",
  "metadata": {
    "foo": "string"
  },
  "name": "name",
  "type": "memory_store",
  "updated_at": "2019-12-27T18:11:19.117Z"
}
```

### Example (Claude Platform on AWS)

```bash
curl https://aws-external-anthropic.$AWS_REGION.api.aws/v1/memory_stores/$MEMORY_STORE_ID \
    -H 'anthropic-version: 2026-10-21' \
    -H 'anthropic-beta: agent-memory-2026-07-22' \
    --aws-sigv4 "aws:amz:$AWS_REGION:aws-external-anthropic" \
    --user "$AWS_ACCESS_KEY_ID:$AWS_SECRET_ACCESS_KEY" \
    -H "x-amz-security-token: $AWS_SESSION_TOKEN" \
    -H "anthropic-workspace-id: $ANTHROPIC_AWS_WORKSPACE_ID"
```

### Example (Google Cloud, Anthropic managed)

```bash
curl https://claude.googleapis.com/v1/projects/$ANTHROPIC_GOOGLE_CLOUD_PROJECT/locations/global/workspaces/$ANTHROPIC_GOOGLE_CLOUD_WORKSPACE_ID/invoke/v1/memory_stores/$MEMORY_STORE_ID \
    -H 'anthropic-version: 2026-10-21' \
    -H 'anthropic-beta: agent-memory-2026-07-22' \
    -H "Authorization: Bearer $(gcloud auth application-default print-access-token)"
```

## Update a Memory Store

**POST** `/v1/memory_stores/{memory_store_id}`

Update a Memory Store

### Path parameters

- `memory_store_id: string`

  The ID of the memory store to update (`memstore_...`).

  The request fails with HTTP status 400 if the store is archived.

### Headers

- `"anthropic-version": optional string`

  The version of the Claude API you want to use.

  Read more about versioning and our version history [here](https://platform.claude.com/docs/en/api/versioning?sdk=http).

- `"anthropic-beta": optional array of AnthropicBeta`

  This endpoint is in beta: requests must send `agent-memory-2026-07-22` or `managed-agents-2026-04-01` in this header.

  - `string`

  - `"computer-use-2024-10-22"`

  - `"computer-use-2025-01-24"`

  - `"output-128k-2025-02-19"`

  - `"mcp-client-2025-04-04"`

  - `"mcp-client-2025-11-20"`

  - `"dev-full-thinking-2025-05-14"`

  - `"interleaved-thinking-2025-05-14"`

  - `"code-execution-2025-05-22"`

  - `"context-1m-2025-08-07"`

  - `"context-management-2025-06-27"`

  - `"model-context-window-exceeded-2025-08-26"`

  - `"fast-mode-2026-02-01"`

  - `"output-300k-2026-03-24"`

  - `"user-profiles-2026-03-24"`

  - `"user-profiles-2026-08-18"`

  - `"user-profiles-2026-09-04"`

  - `"advisor-tool-2026-03-01"`

  - `"managed-agents-2026-04-01"`

  - `"dreaming-2026-04-21"`

  - `"thinking-token-count-2026-05-13"`

  - `"server-side-fallback-2026-06-01"`

  - `"server-side-fallback-2026-07-01"`

  - `"fallback-credit-2026-06-01"`

  - `"fallback-credit-2026-07-01"`

  - `"agent-memory-2026-07-22"`

  - `"mid-conversation-tool-changes-2026-07-01"`

  - `"compact-2026-01-12"`

  - `"computer-use-2025-11-24"`

  - `"mcp-tunnels-2026-06-22"`

  - `"structured-outputs-2025-11-13"`

  - `"task-budgets-2026-03-13"`

  - `"thinking-display-updates-2026-08-18"`

  - `"mid-conversation-output-config-2026-07-01"`

  - `"thinking-binding-controls-2026-08-01"`

  - `"mid-conversation-system-clear-at-2026-08-21"`

  - `"compact-2026-09-04"`

  - `"inline-tools-2026-09-15"`

  - `"mcp-client-2026-09-15"`

  - `"ce-plugins-2026-09-01"`

  - `"spend-limit-reads-2026-09-26"`

  - `"telemetry-destinations-2026-08-11"`

  - `"webhooks-2026-10-07"`

  - `"admin-user-sign-out-2026-10-08"`

  - `"message-threads-2026-08-12"`

  - `"analytics-usage-cost-2026-08-24"`

  - `"experimental-claude-tag-2026-10-21"`

  - `"admin-ip-allowlist-2026-10-22"`

  - `"ce-claude-code-managed-settings-2026-10-06"`

  - `"ce-connectors-2026-09-16"`

  - `"ce-project-tags-2026-10-09"`

  - `"efs-2026-10-01"`

  - `"google-managed-data-controls-2026-09-01"`

  - `"mcp-client-2026-11-21"`

  - `"platform-efs-attestation-2026-11-05"`

  - `"resumption-2026-10-08"`

  - `"thinking-display-titles-2026-12-01"`

  - `"user-profiles-billing-2026-10-01"`

- `"anthropic-workspace-id": optional string`

  Optional header to select the Workspace for this request. The value is a Workspace ID (for example, `wrkspc_011CZkZaBF1tNoB5wlCeusgy`).

  Only needed for credentials that can act on more than one Workspace. A credential that belongs to a specific Workspace may omit it; if sent, it must match that Workspace.

### Body parameters

- `description: optional string or null`

  New description for the store, up to 1,024 characters. Pass an empty string to clear it.

  maxLength: 1024

- `metadata: optional map[string] or null`

  Changes to apply to the memory store's metadata. Keys you leave out keep their values.

  Set a key to a string to add or replace it, or to `null` to remove it. After the change, the metadata can hold at most 16 key-value pairs. Keys are 1 to 64 characters long and values at most 512 characters.

- `name: optional string or null`

  The new name of the memory store, 1 to 255 characters long, without control characters.

  Sessions created after the change use the new name for the store's directory under `/mnt/memory/`.

  minLength: 1, maxLength: 255

### Returns

- `BetaManagedAgentsMemoryStore object`

  A `memory_store`: a named container for agent memories, scoped to a workspace. Attach a store to a session via `resources[]` to mount it as a directory the agent can read and write.

  - `type: "memory_store"`

  - `id: string`

    The unique ID of the memory store (`memstore_...`). Use it to attach the store to a session.

  - `archived_at: string or null`

    When the memory store was archived, in RFC 3339, or `null` if it hasn't been.

    Archiving can't be undone. An archived store can't be attached to new sessions. You can't create or update its memories or update the store. You can still read and delete its memories, redact their versions, and delete the store.

    See the [memory guide](https://platform.claude.com/docs/en/managed-agents/memory?sdk=http#archive-a-store) to learn more about archiving.

    format: date-time

  - `created_at: string`

    When the memory store was created, in RFC 3339.

    format: date-time

  - `description: string`

    Free-text description of what the store contains, up to 1,024 characters. Included in the agent's system prompt when the store is attached, so word it to be useful to the agent. Empty string when unset.

  - `metadata: map[string]`

    Key-value pairs for your own use, such as the end user that the store belongs to.

    A store has at most 16 pairs. Keys are 1 to 64 characters long and values at most 512 characters. You can't filter lists by metadata.

  - `name: string`

    Human-readable name for the store. 1–255 characters. The store's mount-path slug under `/mnt/memory/` is derived from this name.

  - `updated_at: string`

    When the memory store was last changed, in RFC 3339.

    Changing its `name`, `description`, or `metadata` updates it. Archiving the store does too. Changes to the store's memories don't.

    format: date-time

### Example

```bash
curl https://api.anthropic.com/v1/memory_stores/$MEMORY_STORE_ID \
    -H 'Content-Type: application/json' \
    -H 'anthropic-version: 2026-10-21' \
    -H 'anthropic-beta: agent-memory-2026-07-22' \
    -H "Authorization: Bearer $ANTHROPIC_API_KEY" \
    -d '{}'
```

#### Response (200)

```json
{
  "id": "id",
  "archived_at": "2019-12-27T18:11:19.117Z",
  "created_at": "2019-12-27T18:11:19.117Z",
  "description": "description",
  "metadata": {
    "foo": "string"
  },
  "name": "name",
  "type": "memory_store",
  "updated_at": "2019-12-27T18:11:19.117Z"
}
```

### Example (Claude Platform on AWS)

```bash
curl https://aws-external-anthropic.$AWS_REGION.api.aws/v1/memory_stores/$MEMORY_STORE_ID \
    -H 'Content-Type: application/json' \
    -H 'anthropic-version: 2026-10-21' \
    -H 'anthropic-beta: agent-memory-2026-07-22' \
    --aws-sigv4 "aws:amz:$AWS_REGION:aws-external-anthropic" \
    --user "$AWS_ACCESS_KEY_ID:$AWS_SECRET_ACCESS_KEY" \
    -H "x-amz-security-token: $AWS_SESSION_TOKEN" \
    -H "anthropic-workspace-id: $ANTHROPIC_AWS_WORKSPACE_ID" \
    -d '{}'
```

### Example (Google Cloud, Anthropic managed)

```bash
curl https://claude.googleapis.com/v1/projects/$ANTHROPIC_GOOGLE_CLOUD_PROJECT/locations/global/workspaces/$ANTHROPIC_GOOGLE_CLOUD_WORKSPACE_ID/invoke/v1/memory_stores/$MEMORY_STORE_ID \
    -H 'Content-Type: application/json' \
    -H 'anthropic-version: 2026-10-21' \
    -H 'anthropic-beta: agent-memory-2026-07-22' \
    -H "Authorization: Bearer $(gcloud auth application-default print-access-token)" \
    -d '{}'
```

## Delete a Memory Store

**DELETE** `/v1/memory_stores/{memory_store_id}`

Delete a Memory Store

### Path parameters

- `memory_store_id: string`

  The ID of the memory store to delete (`memstore_...`).

  Deleting a store also deletes all its memories and memory versions. It can't be undone.

### Headers

- `"anthropic-version": optional string`

  The version of the Claude API you want to use.

  Read more about versioning and our version history [here](https://platform.claude.com/docs/en/api/versioning?sdk=http).

- `"anthropic-beta": optional array of AnthropicBeta`

  This endpoint is in beta: requests must send `agent-memory-2026-07-22` or `managed-agents-2026-04-01` in this header.

  - `string`

  - `"computer-use-2024-10-22"`

  - `"computer-use-2025-01-24"`

  - `"output-128k-2025-02-19"`

  - `"mcp-client-2025-04-04"`

  - `"mcp-client-2025-11-20"`

  - `"dev-full-thinking-2025-05-14"`

  - `"interleaved-thinking-2025-05-14"`

  - `"code-execution-2025-05-22"`

  - `"context-1m-2025-08-07"`

  - `"context-management-2025-06-27"`

  - `"model-context-window-exceeded-2025-08-26"`

  - `"fast-mode-2026-02-01"`

  - `"output-300k-2026-03-24"`

  - `"user-profiles-2026-03-24"`

  - `"user-profiles-2026-08-18"`

  - `"user-profiles-2026-09-04"`

  - `"advisor-tool-2026-03-01"`

  - `"managed-agents-2026-04-01"`

  - `"dreaming-2026-04-21"`

  - `"thinking-token-count-2026-05-13"`

  - `"server-side-fallback-2026-06-01"`

  - `"server-side-fallback-2026-07-01"`

  - `"fallback-credit-2026-06-01"`

  - `"fallback-credit-2026-07-01"`

  - `"agent-memory-2026-07-22"`

  - `"mid-conversation-tool-changes-2026-07-01"`

  - `"compact-2026-01-12"`

  - `"computer-use-2025-11-24"`

  - `"mcp-tunnels-2026-06-22"`

  - `"structured-outputs-2025-11-13"`

  - `"task-budgets-2026-03-13"`

  - `"thinking-display-updates-2026-08-18"`

  - `"mid-conversation-output-config-2026-07-01"`

  - `"thinking-binding-controls-2026-08-01"`

  - `"mid-conversation-system-clear-at-2026-08-21"`

  - `"compact-2026-09-04"`

  - `"inline-tools-2026-09-15"`

  - `"mcp-client-2026-09-15"`

  - `"ce-plugins-2026-09-01"`

  - `"spend-limit-reads-2026-09-26"`

  - `"telemetry-destinations-2026-08-11"`

  - `"webhooks-2026-10-07"`

  - `"admin-user-sign-out-2026-10-08"`

  - `"message-threads-2026-08-12"`

  - `"analytics-usage-cost-2026-08-24"`

  - `"experimental-claude-tag-2026-10-21"`

  - `"admin-ip-allowlist-2026-10-22"`

  - `"ce-claude-code-managed-settings-2026-10-06"`

  - `"ce-connectors-2026-09-16"`

  - `"ce-project-tags-2026-10-09"`

  - `"efs-2026-10-01"`

  - `"google-managed-data-controls-2026-09-01"`

  - `"mcp-client-2026-11-21"`

  - `"platform-efs-attestation-2026-11-05"`

  - `"resumption-2026-10-08"`

  - `"thinking-display-titles-2026-12-01"`

  - `"user-profiles-billing-2026-10-01"`

- `"anthropic-workspace-id": optional string`

  Optional header to select the Workspace for this request. The value is a Workspace ID (for example, `wrkspc_011CZkZaBF1tNoB5wlCeusgy`).

  Only needed for credentials that can act on more than one Workspace. A credential that belongs to a specific Workspace may omit it; if sent, it must match that Workspace.

### Returns

- `BetaManagedAgentsDeletedMemoryStore object`

  Confirmation that a `memory_store` was deleted.

  - `type: "memory_store_deleted"`

  - `memory_store_id: string`

    ID of the deleted memory store (a `memstore_...` identifier). The store and all its memories and versions are no longer retrievable.

  - `id: string`

    **Deprecated**: Use `memory_store_id` instead.

    ID of the deleted memory store (a `memstore_...` identifier). The store and all its memories and versions are no longer retrievable.

### Example

```bash
curl https://api.anthropic.com/v1/memory_stores/$MEMORY_STORE_ID \
    -X DELETE \
    -H 'anthropic-version: 2026-10-21' \
    -H 'anthropic-beta: agent-memory-2026-07-22' \
    -H "Authorization: Bearer $ANTHROPIC_API_KEY"
```

#### Response (200)

```json
{
  "id": "id",
  "memory_store_id": "memory_store_id",
  "type": "memory_store_deleted"
}
```

### Example (Claude Platform on AWS)

```bash
curl https://aws-external-anthropic.$AWS_REGION.api.aws/v1/memory_stores/$MEMORY_STORE_ID \
    -X DELETE \
    -H 'anthropic-version: 2026-10-21' \
    -H 'anthropic-beta: agent-memory-2026-07-22' \
    --aws-sigv4 "aws:amz:$AWS_REGION:aws-external-anthropic" \
    --user "$AWS_ACCESS_KEY_ID:$AWS_SECRET_ACCESS_KEY" \
    -H "x-amz-security-token: $AWS_SESSION_TOKEN" \
    -H "anthropic-workspace-id: $ANTHROPIC_AWS_WORKSPACE_ID"
```

### Example (Google Cloud, Anthropic managed)

```bash
curl https://claude.googleapis.com/v1/projects/$ANTHROPIC_GOOGLE_CLOUD_PROJECT/locations/global/workspaces/$ANTHROPIC_GOOGLE_CLOUD_WORKSPACE_ID/invoke/v1/memory_stores/$MEMORY_STORE_ID \
    -X DELETE \
    -H 'anthropic-version: 2026-10-21' \
    -H 'anthropic-beta: agent-memory-2026-07-22' \
    -H "Authorization: Bearer $(gcloud auth application-default print-access-token)"
```

## Archive a Memory Store

**POST** `/v1/memory_stores/{memory_store_id}/archive`

Archive a Memory Store

### Path parameters

- `memory_store_id: string`

  The ID of the memory store to archive (`memstore_...`).

  Archiving can't be undone. Archiving a store that is already archived returns it unchanged.

### Headers

- `"anthropic-version": optional string`

  The version of the Claude API you want to use.

  Read more about versioning and our version history [here](https://platform.claude.com/docs/en/api/versioning?sdk=http).

- `"anthropic-beta": optional array of AnthropicBeta`

  This endpoint is in beta: requests must send `agent-memory-2026-07-22` or `managed-agents-2026-04-01` in this header.

  - `string`

  - `"computer-use-2024-10-22"`

  - `"computer-use-2025-01-24"`

  - `"output-128k-2025-02-19"`

  - `"mcp-client-2025-04-04"`

  - `"mcp-client-2025-11-20"`

  - `"dev-full-thinking-2025-05-14"`

  - `"interleaved-thinking-2025-05-14"`

  - `"code-execution-2025-05-22"`

  - `"context-1m-2025-08-07"`

  - `"context-management-2025-06-27"`

  - `"model-context-window-exceeded-2025-08-26"`

  - `"fast-mode-2026-02-01"`

  - `"output-300k-2026-03-24"`

  - `"user-profiles-2026-03-24"`

  - `"user-profiles-2026-08-18"`

  - `"user-profiles-2026-09-04"`

  - `"advisor-tool-2026-03-01"`

  - `"managed-agents-2026-04-01"`

  - `"dreaming-2026-04-21"`

  - `"thinking-token-count-2026-05-13"`

  - `"server-side-fallback-2026-06-01"`

  - `"server-side-fallback-2026-07-01"`

  - `"fallback-credit-2026-06-01"`

  - `"fallback-credit-2026-07-01"`

  - `"agent-memory-2026-07-22"`

  - `"mid-conversation-tool-changes-2026-07-01"`

  - `"compact-2026-01-12"`

  - `"computer-use-2025-11-24"`

  - `"mcp-tunnels-2026-06-22"`

  - `"structured-outputs-2025-11-13"`

  - `"task-budgets-2026-03-13"`

  - `"thinking-display-updates-2026-08-18"`

  - `"mid-conversation-output-config-2026-07-01"`

  - `"thinking-binding-controls-2026-08-01"`

  - `"mid-conversation-system-clear-at-2026-08-21"`

  - `"compact-2026-09-04"`

  - `"inline-tools-2026-09-15"`

  - `"mcp-client-2026-09-15"`

  - `"ce-plugins-2026-09-01"`

  - `"spend-limit-reads-2026-09-26"`

  - `"telemetry-destinations-2026-08-11"`

  - `"webhooks-2026-10-07"`

  - `"admin-user-sign-out-2026-10-08"`

  - `"message-threads-2026-08-12"`

  - `"analytics-usage-cost-2026-08-24"`

  - `"experimental-claude-tag-2026-10-21"`

  - `"admin-ip-allowlist-2026-10-22"`

  - `"ce-claude-code-managed-settings-2026-10-06"`

  - `"ce-connectors-2026-09-16"`

  - `"ce-project-tags-2026-10-09"`

  - `"efs-2026-10-01"`

  - `"google-managed-data-controls-2026-09-01"`

  - `"mcp-client-2026-11-21"`

  - `"platform-efs-attestation-2026-11-05"`

  - `"resumption-2026-10-08"`

  - `"thinking-display-titles-2026-12-01"`

  - `"user-profiles-billing-2026-10-01"`

- `"anthropic-workspace-id": optional string`

  Optional header to select the Workspace for this request. The value is a Workspace ID (for example, `wrkspc_011CZkZaBF1tNoB5wlCeusgy`).

  Only needed for credentials that can act on more than one Workspace. A credential that belongs to a specific Workspace may omit it; if sent, it must match that Workspace.

### Returns

- `BetaManagedAgentsMemoryStore object`

  A `memory_store`: a named container for agent memories, scoped to a workspace. Attach a store to a session via `resources[]` to mount it as a directory the agent can read and write.

  - `type: "memory_store"`

  - `id: string`

    The unique ID of the memory store (`memstore_...`). Use it to attach the store to a session.

  - `archived_at: string or null`

    When the memory store was archived, in RFC 3339, or `null` if it hasn't been.

    Archiving can't be undone. An archived store can't be attached to new sessions. You can't create or update its memories or update the store. You can still read and delete its memories, redact their versions, and delete the store.

    See the [memory guide](https://platform.claude.com/docs/en/managed-agents/memory?sdk=http#archive-a-store) to learn more about archiving.

    format: date-time

  - `created_at: string`

    When the memory store was created, in RFC 3339.

    format: date-time

  - `description: string`

    Free-text description of what the store contains, up to 1,024 characters. Included in the agent's system prompt when the store is attached, so word it to be useful to the agent. Empty string when unset.

  - `metadata: map[string]`

    Key-value pairs for your own use, such as the end user that the store belongs to.

    A store has at most 16 pairs. Keys are 1 to 64 characters long and values at most 512 characters. You can't filter lists by metadata.

  - `name: string`

    Human-readable name for the store. 1–255 characters. The store's mount-path slug under `/mnt/memory/` is derived from this name.

  - `updated_at: string`

    When the memory store was last changed, in RFC 3339.

    Changing its `name`, `description`, or `metadata` updates it. Archiving the store does too. Changes to the store's memories don't.

    format: date-time

### Example

```bash
curl https://api.anthropic.com/v1/memory_stores/$MEMORY_STORE_ID/archive \
    -X POST \
    -H 'Content-Length: 0' \
    -H 'anthropic-version: 2026-10-21' \
    -H 'anthropic-beta: agent-memory-2026-07-22' \
    -H "Authorization: Bearer $ANTHROPIC_API_KEY"
```

#### Response (200)

```json
{
  "id": "id",
  "archived_at": "2019-12-27T18:11:19.117Z",
  "created_at": "2019-12-27T18:11:19.117Z",
  "description": "description",
  "metadata": {
    "foo": "string"
  },
  "name": "name",
  "type": "memory_store",
  "updated_at": "2019-12-27T18:11:19.117Z"
}
```

### Example (Claude Platform on AWS)

```bash
curl https://aws-external-anthropic.$AWS_REGION.api.aws/v1/memory_stores/$MEMORY_STORE_ID/archive \
    -X POST \
    -H 'anthropic-version: 2026-10-21' \
    -H 'anthropic-beta: agent-memory-2026-07-22' \
    --aws-sigv4 "aws:amz:$AWS_REGION:aws-external-anthropic" \
    --user "$AWS_ACCESS_KEY_ID:$AWS_SECRET_ACCESS_KEY" \
    -H "x-amz-security-token: $AWS_SESSION_TOKEN" \
    -H "anthropic-workspace-id: $ANTHROPIC_AWS_WORKSPACE_ID"
```

### Example (Google Cloud, Anthropic managed)

```bash
curl https://claude.googleapis.com/v1/projects/$ANTHROPIC_GOOGLE_CLOUD_PROJECT/locations/global/workspaces/$ANTHROPIC_GOOGLE_CLOUD_WORKSPACE_ID/invoke/v1/memory_stores/$MEMORY_STORE_ID/archive \
    -X POST \
    -H 'Content-Length: 0' \
    -H 'anthropic-version: 2026-10-21' \
    -H 'anthropic-beta: agent-memory-2026-07-22' \
    -H "Authorization: Bearer $(gcloud auth application-default print-access-token)"
```

## Domain types

### Beta Managed Agents Deleted Memory Store

- `BetaManagedAgentsDeletedMemoryStore object`

  Confirmation that a `memory_store` was deleted.

  - `type: "memory_store_deleted"`

  - `memory_store_id: string`

    ID of the deleted memory store (a `memstore_...` identifier). The store and all its memories and versions are no longer retrievable.

  - `id: string`

    **Deprecated**: Use `memory_store_id` instead.

    ID of the deleted memory store (a `memstore_...` identifier). The store and all its memories and versions are no longer retrievable.

### Beta Managed Agents Memory Store

- `BetaManagedAgentsMemoryStore object`

  A `memory_store`: a named container for agent memories, scoped to a workspace. Attach a store to a session via `resources[]` to mount it as a directory the agent can read and write.

  - `type: "memory_store"`

  - `id: string`

    The unique ID of the memory store (`memstore_...`). Use it to attach the store to a session.

  - `archived_at: string or null`

    When the memory store was archived, in RFC 3339, or `null` if it hasn't been.

    Archiving can't be undone. An archived store can't be attached to new sessions. You can't create or update its memories or update the store. You can still read and delete its memories, redact their versions, and delete the store.

    See the [memory guide](https://platform.claude.com/docs/en/managed-agents/memory?sdk=http#archive-a-store) to learn more about archiving.

    format: date-time

  - `created_at: string`

    When the memory store was created, in RFC 3339.

    format: date-time

  - `description: string`

    Free-text description of what the store contains, up to 1,024 characters. Included in the agent's system prompt when the store is attached, so word it to be useful to the agent. Empty string when unset.

  - `metadata: map[string]`

    Key-value pairs for your own use, such as the end user that the store belongs to.

    A store has at most 16 pairs. Keys are 1 to 64 characters long and values at most 512 characters. You can't filter lists by metadata.

  - `name: string`

    Human-readable name for the store. 1–255 characters. The store's mount-path slug under `/mnt/memory/` is derived from this name.

  - `updated_at: string`

    When the memory store was last changed, in RFC 3339.

    Changing its `name`, `description`, or `metadata` updates it. Archiving the store does too. Changes to the store's memories don't.

    format: date-time

## Memory Stores › Memories

### Create a Memory

**POST** `/v1/memory_stores/{memory_store_id}/memories`

Create a Memory

#### Path parameters

- `memory_store_id: string`

  The ID of the memory store to create the memory in (`memstore_...`).

#### Query parameters

- `view: optional BetaManagedAgentsMemoryView`

  Whether a `memory` or `memory_version` in the response includes its `content`. Defaults to `full` on retrieve operations and to `basic` on list, create, and update operations.

  With `full`, list operations return at most 20 items per page.

  - `"basic"`

    Return the object with `content` set to `null`. The `content_size_bytes` and `content_sha256` fields remain populated, so sync clients can diff without fetching content.

  - `"full"`

    Return the object with `content` populated. On list endpoints, `view=full` caps `limit` at 20.

#### Headers

- `"anthropic-version": optional string`

  The version of the Claude API you want to use.

  Read more about versioning and our version history [here](https://platform.claude.com/docs/en/api/versioning?sdk=http).

- `"anthropic-beta": optional array of AnthropicBeta`

  This endpoint is in beta: requests must send `agent-memory-2026-07-22` or `managed-agents-2026-04-01` in this header.

  - `string`

  - `"computer-use-2024-10-22"`

  - `"computer-use-2025-01-24"`

  - `"output-128k-2025-02-19"`

  - `"mcp-client-2025-04-04"`

  - `"mcp-client-2025-11-20"`

  - `"dev-full-thinking-2025-05-14"`

  - `"interleaved-thinking-2025-05-14"`

  - `"code-execution-2025-05-22"`

  - `"context-1m-2025-08-07"`

  - `"context-management-2025-06-27"`

  - `"model-context-window-exceeded-2025-08-26"`

  - `"fast-mode-2026-02-01"`

  - `"output-300k-2026-03-24"`

  - `"user-profiles-2026-03-24"`

  - `"user-profiles-2026-08-18"`

  - `"user-profiles-2026-09-04"`

  - `"advisor-tool-2026-03-01"`

  - `"managed-agents-2026-04-01"`

  - `"dreaming-2026-04-21"`

  - `"thinking-token-count-2026-05-13"`

  - `"server-side-fallback-2026-06-01"`

  - `"server-side-fallback-2026-07-01"`

  - `"fallback-credit-2026-06-01"`

  - `"fallback-credit-2026-07-01"`

  - `"agent-memory-2026-07-22"`

  - `"mid-conversation-tool-changes-2026-07-01"`

  - `"compact-2026-01-12"`

  - `"computer-use-2025-11-24"`

  - `"mcp-tunnels-2026-06-22"`

  - `"structured-outputs-2025-11-13"`

  - `"task-budgets-2026-03-13"`

  - `"thinking-display-updates-2026-08-18"`

  - `"mid-conversation-output-config-2026-07-01"`

  - `"thinking-binding-controls-2026-08-01"`

  - `"mid-conversation-system-clear-at-2026-08-21"`

  - `"compact-2026-09-04"`

  - `"inline-tools-2026-09-15"`

  - `"mcp-client-2026-09-15"`

  - `"ce-plugins-2026-09-01"`

  - `"spend-limit-reads-2026-09-26"`

  - `"telemetry-destinations-2026-08-11"`

  - `"webhooks-2026-10-07"`

  - `"admin-user-sign-out-2026-10-08"`

  - `"message-threads-2026-08-12"`

  - `"analytics-usage-cost-2026-08-24"`

  - `"experimental-claude-tag-2026-10-21"`

  - `"admin-ip-allowlist-2026-10-22"`

  - `"ce-claude-code-managed-settings-2026-10-06"`

  - `"ce-connectors-2026-09-16"`

  - `"ce-project-tags-2026-10-09"`

  - `"efs-2026-10-01"`

  - `"google-managed-data-controls-2026-09-01"`

  - `"mcp-client-2026-11-21"`

  - `"platform-efs-attestation-2026-11-05"`

  - `"resumption-2026-10-08"`

  - `"thinking-display-titles-2026-12-01"`

  - `"user-profiles-billing-2026-10-01"`

- `"anthropic-workspace-id": optional string`

  Optional header to select the Workspace for this request. The value is a Workspace ID (for example, `wrkspc_011CZkZaBF1tNoB5wlCeusgy`).

  Only needed for credentials that can act on more than one Workspace. A credential that belongs to a specific Workspace may omit it; if sent, it must match that Workspace.

#### Body parameters

- `content: string or null`

  The UTF-8 text content of the new memory. Pass `""` to create an empty memory.

  The maximum size is 100 kB (102,400 bytes).

- `path: string`

  The path of the new memory, such as `/projects/foo/notes.md`. Paths are case-sensitive.

  A path starts with `/` and has 1 to 20 segments. A segment can't be empty and can't be `.` or `..`. A path can't contain control characters, format characters, or the line and paragraph separators U+2028 and U+2029. It must be in Unicode Normalization Form C and at most 1,024 bytes long.

  minLength: 2, maxLength: 1024, pattern: ^(/[^/ ]+)+$

#### Returns

- `BetaManagedAgentsMemory object`

  A text document at a path inside a memory store.

  `content` is `null` when the response uses `view=basic`. `content_size_bytes` and `content_sha256` are always set, so you can detect changes without fetching the content. To retrieve, update, or delete a memory, pass its ID, which stays the same when its path changes.

  See the [memory guide](https://platform.claude.com/docs/en/managed-agents/memory?sdk=http#view-and-edit-memories) to learn more about working with memories.

  - `type: "memory"`

  - `id: string`

    The unique ID of the memory (`mem_...`). It stays the same when the memory's path changes.

    To retrieve, update, or delete the memory, pass this ID.

  - `content_sha256: string`

    Lowercase hex SHA-256 digest of the UTF-8 `content` bytes (64 characters). The server applies no normalization, so clients can compute the same hash locally for staleness checks and as the value for a `content_sha256` precondition on update. Always populated, regardless of `view`.

  - `content_size_bytes: number`

    The size of the memory's `content` in UTF-8 bytes. It is set regardless of `view`.

    format: int32

  - `created_at: string`

    When this memory was created, in RFC 3339 format.

    format: date-time

  - `memory_store_id: string`

    ID of the memory store this memory belongs to (a `memstore_...` value).

  - `memory_version_id: string`

    The ID of the memory version that holds the memory's current content (`memver_...`).

    Memory versions don't have a flag that marks the latest one. Compare their IDs with this field instead.

    See the [memory guide](https://platform.claude.com/docs/en/managed-agents/memory?sdk=http#audit-memory-changes) to learn more about memory versions.

  - `path: string`

    Hierarchical path of the memory within the store, e.g. `/projects/foo/notes.md`. Always starts with `/`. Paths are case-sensitive and unique within a store. Maximum 1,024 bytes.

  - `updated_at: string`

    When the memory was last changed, in RFC 3339.

    To find out who made the change, look at `created_by` on the memory version that `memory_version_id` references.

    format: date-time

  - `content: optional string or null`

    The memory's UTF-8 text content, or `null` when the response uses `view=basic`.

    The maximum size is 100 kB (102,400 bytes).

#### Example

```bash
curl https://api.anthropic.com/v1/memory_stores/$MEMORY_STORE_ID/memories \
    -H 'Content-Type: application/json' \
    -H 'anthropic-version: 2026-10-21' \
    -H 'anthropic-beta: agent-memory-2026-07-22' \
    -H "Authorization: Bearer $ANTHROPIC_API_KEY" \
    -d '{
          "content": "content",
          "path": "/P"
        }'
```

##### Response (200)

```json
{
  "id": "id",
  "content_sha256": "content_sha256",
  "content_size_bytes": 0,
  "created_at": "2019-12-27T18:11:19.117Z",
  "memory_store_id": "memory_store_id",
  "memory_version_id": "memory_version_id",
  "path": "path",
  "type": "memory",
  "updated_at": "2019-12-27T18:11:19.117Z",
  "content": "content"
}
```

#### Example (Claude Platform on AWS)

```bash
curl https://aws-external-anthropic.$AWS_REGION.api.aws/v1/memory_stores/$MEMORY_STORE_ID/memories \
    -H 'Content-Type: application/json' \
    -H 'anthropic-version: 2026-10-21' \
    -H 'anthropic-beta: agent-memory-2026-07-22' \
    --aws-sigv4 "aws:amz:$AWS_REGION:aws-external-anthropic" \
    --user "$AWS_ACCESS_KEY_ID:$AWS_SECRET_ACCESS_KEY" \
    -H "x-amz-security-token: $AWS_SESSION_TOKEN" \
    -H "anthropic-workspace-id: $ANTHROPIC_AWS_WORKSPACE_ID" \
    -d '{
          "content": "content",
          "path": "/P"
        }'
```

#### Example (Google Cloud, Anthropic managed)

```bash
curl https://claude.googleapis.com/v1/projects/$ANTHROPIC_GOOGLE_CLOUD_PROJECT/locations/global/workspaces/$ANTHROPIC_GOOGLE_CLOUD_WORKSPACE_ID/invoke/v1/memory_stores/$MEMORY_STORE_ID/memories \
    -H 'Content-Type: application/json' \
    -H 'anthropic-version: 2026-10-21' \
    -H 'anthropic-beta: agent-memory-2026-07-22' \
    -H "Authorization: Bearer $(gcloud auth application-default print-access-token)" \
    -d '{
          "content": "content",
          "path": "/P"
        }'
```

### List Memories

**GET** `/v1/memory_stores/{memory_store_id}/memories`

List Memories

#### Path parameters

- `memory_store_id: string`

  The ID of the memory store to list memories from (`memstore_...`).

#### Query parameters

- `depth: optional number`

  How far below `path_prefix` to list. Defaults to `0`, which lists every memory below the prefix.

  Pass `1` to list only the direct children. Deeper memories are then grouped into `memory_prefix` items.

  format: int32, maximum: 1

- `limit: optional number`

  The maximum number of items to return per page, from 1 to 100. Defaults to 20.

  With `view=full`, a page holds at most 20 items. `memory` and `memory_prefix` items both count toward the limit.

  format: int32

- `page: optional string`

  The `next_page` value from a previous response, to get the next page. Omit it to get the first page.

- `path_prefix: optional string`

  Return only memories whose path starts with this prefix, such as `/notes/`. This value appears in request URLs. Do not include secrets or personally identifiable information.

  Omit it to list the whole store. The prefix must end with `/` and matches whole segments, so `/notes/` matches `/notes/todo.md` but not `/notes-archive/todo.md`.

- `view: optional BetaManagedAgentsMemoryView`

  Whether each memory in the response includes `content`. Defaults to `basic`, which sets it to `null`.

  With `full`, a page holds at most 20 items.

  - `"basic"`

    Return the object with `content` set to `null`. The `content_size_bytes` and `content_sha256` fields remain populated, so sync clients can diff without fetching content.

  - `"full"`

    Return the object with `content` populated. On list endpoints, `view=full` caps `limit` at 20.

#### Headers

- `"anthropic-version": optional string`

  The version of the Claude API you want to use.

  Read more about versioning and our version history [here](https://platform.claude.com/docs/en/api/versioning?sdk=http).

- `"anthropic-beta": optional array of AnthropicBeta`

  This endpoint is in beta: requests must send `agent-memory-2026-07-22` or `managed-agents-2026-04-01` in this header.

  - `string`

  - `"computer-use-2024-10-22"`

  - `"computer-use-2025-01-24"`

  - `"output-128k-2025-02-19"`

  - `"mcp-client-2025-04-04"`

  - `"mcp-client-2025-11-20"`

  - `"dev-full-thinking-2025-05-14"`

  - `"interleaved-thinking-2025-05-14"`

  - `"code-execution-2025-05-22"`

  - `"context-1m-2025-08-07"`

  - `"context-management-2025-06-27"`

  - `"model-context-window-exceeded-2025-08-26"`

  - `"fast-mode-2026-02-01"`

  - `"output-300k-2026-03-24"`

  - `"user-profiles-2026-03-24"`

  - `"user-profiles-2026-08-18"`

  - `"user-profiles-2026-09-04"`

  - `"advisor-tool-2026-03-01"`

  - `"managed-agents-2026-04-01"`

  - `"dreaming-2026-04-21"`

  - `"thinking-token-count-2026-05-13"`

  - `"server-side-fallback-2026-06-01"`

  - `"server-side-fallback-2026-07-01"`

  - `"fallback-credit-2026-06-01"`

  - `"fallback-credit-2026-07-01"`

  - `"agent-memory-2026-07-22"`

  - `"mid-conversation-tool-changes-2026-07-01"`

  - `"compact-2026-01-12"`

  - `"computer-use-2025-11-24"`

  - `"mcp-tunnels-2026-06-22"`

  - `"structured-outputs-2025-11-13"`

  - `"task-budgets-2026-03-13"`

  - `"thinking-display-updates-2026-08-18"`

  - `"mid-conversation-output-config-2026-07-01"`

  - `"thinking-binding-controls-2026-08-01"`

  - `"mid-conversation-system-clear-at-2026-08-21"`

  - `"compact-2026-09-04"`

  - `"inline-tools-2026-09-15"`

  - `"mcp-client-2026-09-15"`

  - `"ce-plugins-2026-09-01"`

  - `"spend-limit-reads-2026-09-26"`

  - `"telemetry-destinations-2026-08-11"`

  - `"webhooks-2026-10-07"`

  - `"admin-user-sign-out-2026-10-08"`

  - `"message-threads-2026-08-12"`

  - `"analytics-usage-cost-2026-08-24"`

  - `"experimental-claude-tag-2026-10-21"`

  - `"admin-ip-allowlist-2026-10-22"`

  - `"ce-claude-code-managed-settings-2026-10-06"`

  - `"ce-connectors-2026-09-16"`

  - `"ce-project-tags-2026-10-09"`

  - `"efs-2026-10-01"`

  - `"google-managed-data-controls-2026-09-01"`

  - `"mcp-client-2026-11-21"`

  - `"platform-efs-attestation-2026-11-05"`

  - `"resumption-2026-10-08"`

  - `"thinking-display-titles-2026-12-01"`

  - `"user-profiles-billing-2026-10-01"`

- `"anthropic-workspace-id": optional string`

  Optional header to select the Workspace for this request. The value is a Workspace ID (for example, `wrkspc_011CZkZaBF1tNoB5wlCeusgy`).

  Only needed for credentials that can act on more than one Workspace. A credential that belongs to a specific Workspace may omit it; if sent, it must match that Workspace.

#### Returns

- `data: optional array of BetaManagedAgentsMemoryListItem`

  One page of results. Each item is either a `memory` object or, when `depth` was set, a `memory_prefix` rollup marker. Items are returned in a stable, server-defined order.

  - `BetaManagedAgentsMemory object`

    A text document at a path inside a memory store.

    `content` is `null` when the response uses `view=basic`. `content_size_bytes` and `content_sha256` are always set, so you can detect changes without fetching the content. To retrieve, update, or delete a memory, pass its ID, which stays the same when its path changes.

    See the [memory guide](https://platform.claude.com/docs/en/managed-agents/memory?sdk=http#view-and-edit-memories) to learn more about working with memories.

    - `type: "memory"`

    - `id: string`

      The unique ID of the memory (`mem_...`). It stays the same when the memory's path changes.

      To retrieve, update, or delete the memory, pass this ID.

    - `content_sha256: string`

      Lowercase hex SHA-256 digest of the UTF-8 `content` bytes (64 characters). The server applies no normalization, so clients can compute the same hash locally for staleness checks and as the value for a `content_sha256` precondition on update. Always populated, regardless of `view`.

    - `content_size_bytes: number`

      The size of the memory's `content` in UTF-8 bytes. It is set regardless of `view`.

      format: int32

    - `created_at: string`

      When this memory was created, in RFC 3339 format.

      format: date-time

    - `memory_store_id: string`

      ID of the memory store this memory belongs to (a `memstore_...` value).

    - `memory_version_id: string`

      The ID of the memory version that holds the memory's current content (`memver_...`).

      Memory versions don't have a flag that marks the latest one. Compare their IDs with this field instead.

      See the [memory guide](https://platform.claude.com/docs/en/managed-agents/memory?sdk=http#audit-memory-changes) to learn more about memory versions.

    - `path: string`

      Hierarchical path of the memory within the store, e.g. `/projects/foo/notes.md`. Always starts with `/`. Paths are case-sensitive and unique within a store. Maximum 1,024 bytes.

    - `updated_at: string`

      When the memory was last changed, in RFC 3339.

      To find out who made the change, look at `created_by` on the memory version that `memory_version_id` references.

      format: date-time

    - `content: optional string or null`

      The memory's UTF-8 text content, or `null` when the response uses `view=basic`.

      The maximum size is 100 kB (102,400 bytes).

  - `BetaManagedAgentsMemoryPrefix object`

    A directory marker that [List Memories](https://platform.claude.com/docs/en/api/beta/memory_stores/memories/list?sdk=http) returns instead of the memories below the requested `depth`.

    It stands for one or more memories whose paths start with `path`. It isn't a stored object and doesn't have an ID. Each marker counts toward the page `limit`.

    - `type: "memory_prefix"`

    - `path: string`

      The rolled-up path prefix, including a trailing `/` (e.g. `/projects/foo/`). Pass this value as `path_prefix` on a subsequent list call to drill into the directory.

- `next_page: optional string or null`

  The value to pass as `page` to get the next page, or `null` if there are no more results.

#### Example

```bash
curl https://api.anthropic.com/v1/memory_stores/$MEMORY_STORE_ID/memories \
    -H 'anthropic-version: 2026-10-21' \
    -H 'anthropic-beta: agent-memory-2026-07-22' \
    -H "Authorization: Bearer $ANTHROPIC_API_KEY"
```

##### Response (200)

```json
{
  "data": [
    {
      "id": "mem_011CZkZ9X2dpNyB6YbtxvB6e",
      "content_sha256": "ba7936d94c84d948a2232088f78228f175df6a8353b2d5bc9228eee5794a0024",
      "content_size_bytes": 28,
      "created_at": "2026-03-15T10:00:00Z",
      "memory_store_id": "memstore_01Wf3kQ8tZxB2mVr7HcJ4aNd",
      "memory_version_id": "memver_011CZkZBJq5dWxk9fVLNcPht",
      "path": "/preferences/formatting.md",
      "type": "memory",
      "updated_at": "2026-03-15T10:00:00Z",
      "content": null
    }
  ],
  "next_page": "page_MjAyNS0wNS0xNFQwMDowMDowMFo="
}
```

#### Example (Claude Platform on AWS)

```bash
curl https://aws-external-anthropic.$AWS_REGION.api.aws/v1/memory_stores/$MEMORY_STORE_ID/memories \
    -H 'anthropic-version: 2026-10-21' \
    -H 'anthropic-beta: agent-memory-2026-07-22' \
    --aws-sigv4 "aws:amz:$AWS_REGION:aws-external-anthropic" \
    --user "$AWS_ACCESS_KEY_ID:$AWS_SECRET_ACCESS_KEY" \
    -H "x-amz-security-token: $AWS_SESSION_TOKEN" \
    -H "anthropic-workspace-id: $ANTHROPIC_AWS_WORKSPACE_ID"
```

#### Example (Google Cloud, Anthropic managed)

```bash
curl https://claude.googleapis.com/v1/projects/$ANTHROPIC_GOOGLE_CLOUD_PROJECT/locations/global/workspaces/$ANTHROPIC_GOOGLE_CLOUD_WORKSPACE_ID/invoke/v1/memory_stores/$MEMORY_STORE_ID/memories \
    -H 'anthropic-version: 2026-10-21' \
    -H 'anthropic-beta: agent-memory-2026-07-22' \
    -H "Authorization: Bearer $(gcloud auth application-default print-access-token)"
```

### Retrieve a Memory

**GET** `/v1/memory_stores/{memory_store_id}/memories/{memory_id}`

Retrieve a Memory

#### Path parameters

- `memory_store_id: string`

  The ID of the memory store that holds the memory (`memstore_...`).

- `memory_id: string`

  The ID of the memory to retrieve (`mem_...`).

#### Query parameters

- `view: optional BetaManagedAgentsMemoryView`

  Whether a `memory` or `memory_version` in the response includes its `content`. Defaults to `full` on retrieve operations and to `basic` on list, create, and update operations.

  With `full`, list operations return at most 20 items per page.

  - `"basic"`

    Return the object with `content` set to `null`. The `content_size_bytes` and `content_sha256` fields remain populated, so sync clients can diff without fetching content.

  - `"full"`

    Return the object with `content` populated. On list endpoints, `view=full` caps `limit` at 20.

#### Headers

- `"anthropic-version": optional string`

  The version of the Claude API you want to use.

  Read more about versioning and our version history [here](https://platform.claude.com/docs/en/api/versioning?sdk=http).

- `"anthropic-beta": optional array of AnthropicBeta`

  This endpoint is in beta: requests must send `agent-memory-2026-07-22` or `managed-agents-2026-04-01` in this header.

  - `string`

  - `"computer-use-2024-10-22"`

  - `"computer-use-2025-01-24"`

  - `"output-128k-2025-02-19"`

  - `"mcp-client-2025-04-04"`

  - `"mcp-client-2025-11-20"`

  - `"dev-full-thinking-2025-05-14"`

  - `"interleaved-thinking-2025-05-14"`

  - `"code-execution-2025-05-22"`

  - `"context-1m-2025-08-07"`

  - `"context-management-2025-06-27"`

  - `"model-context-window-exceeded-2025-08-26"`

  - `"fast-mode-2026-02-01"`

  - `"output-300k-2026-03-24"`

  - `"user-profiles-2026-03-24"`

  - `"user-profiles-2026-08-18"`

  - `"user-profiles-2026-09-04"`

  - `"advisor-tool-2026-03-01"`

  - `"managed-agents-2026-04-01"`

  - `"dreaming-2026-04-21"`

  - `"thinking-token-count-2026-05-13"`

  - `"server-side-fallback-2026-06-01"`

  - `"server-side-fallback-2026-07-01"`

  - `"fallback-credit-2026-06-01"`

  - `"fallback-credit-2026-07-01"`

  - `"agent-memory-2026-07-22"`

  - `"mid-conversation-tool-changes-2026-07-01"`

  - `"compact-2026-01-12"`

  - `"computer-use-2025-11-24"`

  - `"mcp-tunnels-2026-06-22"`

  - `"structured-outputs-2025-11-13"`

  - `"task-budgets-2026-03-13"`

  - `"thinking-display-updates-2026-08-18"`

  - `"mid-conversation-output-config-2026-07-01"`

  - `"thinking-binding-controls-2026-08-01"`

  - `"mid-conversation-system-clear-at-2026-08-21"`

  - `"compact-2026-09-04"`

  - `"inline-tools-2026-09-15"`

  - `"mcp-client-2026-09-15"`

  - `"ce-plugins-2026-09-01"`

  - `"spend-limit-reads-2026-09-26"`

  - `"telemetry-destinations-2026-08-11"`

  - `"webhooks-2026-10-07"`

  - `"admin-user-sign-out-2026-10-08"`

  - `"message-threads-2026-08-12"`

  - `"analytics-usage-cost-2026-08-24"`

  - `"experimental-claude-tag-2026-10-21"`

  - `"admin-ip-allowlist-2026-10-22"`

  - `"ce-claude-code-managed-settings-2026-10-06"`

  - `"ce-connectors-2026-09-16"`

  - `"ce-project-tags-2026-10-09"`

  - `"efs-2026-10-01"`

  - `"google-managed-data-controls-2026-09-01"`

  - `"mcp-client-2026-11-21"`

  - `"platform-efs-attestation-2026-11-05"`

  - `"resumption-2026-10-08"`

  - `"thinking-display-titles-2026-12-01"`

  - `"user-profiles-billing-2026-10-01"`

- `"anthropic-workspace-id": optional string`

  Optional header to select the Workspace for this request. The value is a Workspace ID (for example, `wrkspc_011CZkZaBF1tNoB5wlCeusgy`).

  Only needed for credentials that can act on more than one Workspace. A credential that belongs to a specific Workspace may omit it; if sent, it must match that Workspace.

#### Returns

- `BetaManagedAgentsMemory object`

  A text document at a path inside a memory store.

  `content` is `null` when the response uses `view=basic`. `content_size_bytes` and `content_sha256` are always set, so you can detect changes without fetching the content. To retrieve, update, or delete a memory, pass its ID, which stays the same when its path changes.

  See the [memory guide](https://platform.claude.com/docs/en/managed-agents/memory?sdk=http#view-and-edit-memories) to learn more about working with memories.

  - `type: "memory"`

  - `id: string`

    The unique ID of the memory (`mem_...`). It stays the same when the memory's path changes.

    To retrieve, update, or delete the memory, pass this ID.

  - `content_sha256: string`

    Lowercase hex SHA-256 digest of the UTF-8 `content` bytes (64 characters). The server applies no normalization, so clients can compute the same hash locally for staleness checks and as the value for a `content_sha256` precondition on update. Always populated, regardless of `view`.

  - `content_size_bytes: number`

    The size of the memory's `content` in UTF-8 bytes. It is set regardless of `view`.

    format: int32

  - `created_at: string`

    When this memory was created, in RFC 3339 format.

    format: date-time

  - `memory_store_id: string`

    ID of the memory store this memory belongs to (a `memstore_...` value).

  - `memory_version_id: string`

    The ID of the memory version that holds the memory's current content (`memver_...`).

    Memory versions don't have a flag that marks the latest one. Compare their IDs with this field instead.

    See the [memory guide](https://platform.claude.com/docs/en/managed-agents/memory?sdk=http#audit-memory-changes) to learn more about memory versions.

  - `path: string`

    Hierarchical path of the memory within the store, e.g. `/projects/foo/notes.md`. Always starts with `/`. Paths are case-sensitive and unique within a store. Maximum 1,024 bytes.

  - `updated_at: string`

    When the memory was last changed, in RFC 3339.

    To find out who made the change, look at `created_by` on the memory version that `memory_version_id` references.

    format: date-time

  - `content: optional string or null`

    The memory's UTF-8 text content, or `null` when the response uses `view=basic`.

    The maximum size is 100 kB (102,400 bytes).

#### Example

```bash
curl https://api.anthropic.com/v1/memory_stores/$MEMORY_STORE_ID/memories/$MEMORY_ID \
    -H 'anthropic-version: 2026-10-21' \
    -H 'anthropic-beta: agent-memory-2026-07-22' \
    -H "Authorization: Bearer $ANTHROPIC_API_KEY"
```

##### Response (200)

```json
{
  "id": "id",
  "content_sha256": "content_sha256",
  "content_size_bytes": 0,
  "created_at": "2019-12-27T18:11:19.117Z",
  "memory_store_id": "memory_store_id",
  "memory_version_id": "memory_version_id",
  "path": "path",
  "type": "memory",
  "updated_at": "2019-12-27T18:11:19.117Z",
  "content": "content"
}
```

#### Example (Claude Platform on AWS)

```bash
curl https://aws-external-anthropic.$AWS_REGION.api.aws/v1/memory_stores/$MEMORY_STORE_ID/memories/$MEMORY_ID \
    -H 'anthropic-version: 2026-10-21' \
    -H 'anthropic-beta: agent-memory-2026-07-22' \
    --aws-sigv4 "aws:amz:$AWS_REGION:aws-external-anthropic" \
    --user "$AWS_ACCESS_KEY_ID:$AWS_SECRET_ACCESS_KEY" \
    -H "x-amz-security-token: $AWS_SESSION_TOKEN" \
    -H "anthropic-workspace-id: $ANTHROPIC_AWS_WORKSPACE_ID"
```

#### Example (Google Cloud, Anthropic managed)

```bash
curl https://claude.googleapis.com/v1/projects/$ANTHROPIC_GOOGLE_CLOUD_PROJECT/locations/global/workspaces/$ANTHROPIC_GOOGLE_CLOUD_WORKSPACE_ID/invoke/v1/memory_stores/$MEMORY_STORE_ID/memories/$MEMORY_ID \
    -H 'anthropic-version: 2026-10-21' \
    -H 'anthropic-beta: agent-memory-2026-07-22' \
    -H "Authorization: Bearer $(gcloud auth application-default print-access-token)"
```

### Update a Memory

**POST** `/v1/memory_stores/{memory_store_id}/memories/{memory_id}`

Update a Memory

#### Path parameters

- `memory_store_id: string`

  The ID of the memory store that holds the memory (`memstore_...`).

- `memory_id: string`

  The ID of the memory to update (`mem_...`).

#### Query parameters

- `view: optional BetaManagedAgentsMemoryView`

  Whether a `memory` or `memory_version` in the response includes its `content`. Defaults to `full` on retrieve operations and to `basic` on list, create, and update operations.

  With `full`, list operations return at most 20 items per page.

  - `"basic"`

    Return the object with `content` set to `null`. The `content_size_bytes` and `content_sha256` fields remain populated, so sync clients can diff without fetching content.

  - `"full"`

    Return the object with `content` populated. On list endpoints, `view=full` caps `limit` at 20.

#### Headers

- `"anthropic-version": optional string`

  The version of the Claude API you want to use.

  Read more about versioning and our version history [here](https://platform.claude.com/docs/en/api/versioning?sdk=http).

- `"anthropic-beta": optional array of AnthropicBeta`

  This endpoint is in beta: requests must send `agent-memory-2026-07-22` or `managed-agents-2026-04-01` in this header.

  - `string`

  - `"computer-use-2024-10-22"`

  - `"computer-use-2025-01-24"`

  - `"output-128k-2025-02-19"`

  - `"mcp-client-2025-04-04"`

  - `"mcp-client-2025-11-20"`

  - `"dev-full-thinking-2025-05-14"`

  - `"interleaved-thinking-2025-05-14"`

  - `"code-execution-2025-05-22"`

  - `"context-1m-2025-08-07"`

  - `"context-management-2025-06-27"`

  - `"model-context-window-exceeded-2025-08-26"`

  - `"fast-mode-2026-02-01"`

  - `"output-300k-2026-03-24"`

  - `"user-profiles-2026-03-24"`

  - `"user-profiles-2026-08-18"`

  - `"user-profiles-2026-09-04"`

  - `"advisor-tool-2026-03-01"`

  - `"managed-agents-2026-04-01"`

  - `"dreaming-2026-04-21"`

  - `"thinking-token-count-2026-05-13"`

  - `"server-side-fallback-2026-06-01"`

  - `"server-side-fallback-2026-07-01"`

  - `"fallback-credit-2026-06-01"`

  - `"fallback-credit-2026-07-01"`

  - `"agent-memory-2026-07-22"`

  - `"mid-conversation-tool-changes-2026-07-01"`

  - `"compact-2026-01-12"`

  - `"computer-use-2025-11-24"`

  - `"mcp-tunnels-2026-06-22"`

  - `"structured-outputs-2025-11-13"`

  - `"task-budgets-2026-03-13"`

  - `"thinking-display-updates-2026-08-18"`

  - `"mid-conversation-output-config-2026-07-01"`

  - `"thinking-binding-controls-2026-08-01"`

  - `"mid-conversation-system-clear-at-2026-08-21"`

  - `"compact-2026-09-04"`

  - `"inline-tools-2026-09-15"`

  - `"mcp-client-2026-09-15"`

  - `"ce-plugins-2026-09-01"`

  - `"spend-limit-reads-2026-09-26"`

  - `"telemetry-destinations-2026-08-11"`

  - `"webhooks-2026-10-07"`

  - `"admin-user-sign-out-2026-10-08"`

  - `"message-threads-2026-08-12"`

  - `"analytics-usage-cost-2026-08-24"`

  - `"experimental-claude-tag-2026-10-21"`

  - `"admin-ip-allowlist-2026-10-22"`

  - `"ce-claude-code-managed-settings-2026-10-06"`

  - `"ce-connectors-2026-09-16"`

  - `"ce-project-tags-2026-10-09"`

  - `"efs-2026-10-01"`

  - `"google-managed-data-controls-2026-09-01"`

  - `"mcp-client-2026-11-21"`

  - `"platform-efs-attestation-2026-11-05"`

  - `"resumption-2026-10-08"`

  - `"thinking-display-titles-2026-12-01"`

  - `"user-profiles-billing-2026-10-01"`

- `"anthropic-workspace-id": optional string`

  Optional header to select the Workspace for this request. The value is a Workspace ID (for example, `wrkspc_011CZkZaBF1tNoB5wlCeusgy`).

  Only needed for credentials that can act on more than one Workspace. A credential that belongs to a specific Workspace may omit it; if sent, it must match that Workspace.

#### Body parameters

- `content: optional string or null`

  New UTF-8 text content for the memory. Maximum 100 kB (102,400 bytes). Omit to leave the content unchanged (e.g., for a rename-only update).

- `path: optional string or null`

  The new path of the memory, which renames it. Omit it to keep the current path.

  The memory keeps its `id`. A path starts with `/` and has 1 to 20 segments. A segment can't be empty and can't be `.` or `..`. A path can't contain control characters, format characters, or the line and paragraph separators U+2028 and U+2029. It must be in Unicode Normalization Form C and at most 1,024 bytes long. Paths are case-sensitive.

  minLength: 2, maxLength: 1024, pattern: ^(/[^/ ]+)+$

- `precondition: optional BetaManagedAgentsPrecondition`

  The condition that the memory must meet for the update to apply. Omit it to update unconditionally.

  If the condition fails, the request fails with HTTP status 409.

  - `type: "content_sha256"`

  - `content_sha256: optional string`

    Expected `content_sha256` of the stored memory (64 lowercase hexadecimal characters). Typically the `content_sha256` returned by a prior read or list call. Because the server applies no content normalization, clients can also compute this locally as the SHA-256 of the UTF-8 content bytes.

    pattern: ^[a-f0-9]{64}$

#### Returns

- `BetaManagedAgentsMemory object`

  A text document at a path inside a memory store.

  `content` is `null` when the response uses `view=basic`. `content_size_bytes` and `content_sha256` are always set, so you can detect changes without fetching the content. To retrieve, update, or delete a memory, pass its ID, which stays the same when its path changes.

  See the [memory guide](https://platform.claude.com/docs/en/managed-agents/memory?sdk=http#view-and-edit-memories) to learn more about working with memories.

  - `type: "memory"`

  - `id: string`

    The unique ID of the memory (`mem_...`). It stays the same when the memory's path changes.

    To retrieve, update, or delete the memory, pass this ID.

  - `content_sha256: string`

    Lowercase hex SHA-256 digest of the UTF-8 `content` bytes (64 characters). The server applies no normalization, so clients can compute the same hash locally for staleness checks and as the value for a `content_sha256` precondition on update. Always populated, regardless of `view`.

  - `content_size_bytes: number`

    The size of the memory's `content` in UTF-8 bytes. It is set regardless of `view`.

    format: int32

  - `created_at: string`

    When this memory was created, in RFC 3339 format.

    format: date-time

  - `memory_store_id: string`

    ID of the memory store this memory belongs to (a `memstore_...` value).

  - `memory_version_id: string`

    The ID of the memory version that holds the memory's current content (`memver_...`).

    Memory versions don't have a flag that marks the latest one. Compare their IDs with this field instead.

    See the [memory guide](https://platform.claude.com/docs/en/managed-agents/memory?sdk=http#audit-memory-changes) to learn more about memory versions.

  - `path: string`

    Hierarchical path of the memory within the store, e.g. `/projects/foo/notes.md`. Always starts with `/`. Paths are case-sensitive and unique within a store. Maximum 1,024 bytes.

  - `updated_at: string`

    When the memory was last changed, in RFC 3339.

    To find out who made the change, look at `created_by` on the memory version that `memory_version_id` references.

    format: date-time

  - `content: optional string or null`

    The memory's UTF-8 text content, or `null` when the response uses `view=basic`.

    The maximum size is 100 kB (102,400 bytes).

#### Example

```bash
curl https://api.anthropic.com/v1/memory_stores/$MEMORY_STORE_ID/memories/$MEMORY_ID \
    -H 'Content-Type: application/json' \
    -H 'anthropic-version: 2026-10-21' \
    -H 'anthropic-beta: agent-memory-2026-07-22' \
    -H "Authorization: Bearer $ANTHROPIC_API_KEY" \
    -d '{}'
```

##### Response (200)

```json
{
  "id": "id",
  "content_sha256": "content_sha256",
  "content_size_bytes": 0,
  "created_at": "2019-12-27T18:11:19.117Z",
  "memory_store_id": "memory_store_id",
  "memory_version_id": "memory_version_id",
  "path": "path",
  "type": "memory",
  "updated_at": "2019-12-27T18:11:19.117Z",
  "content": "content"
}
```

#### Example (Claude Platform on AWS)

```bash
curl https://aws-external-anthropic.$AWS_REGION.api.aws/v1/memory_stores/$MEMORY_STORE_ID/memories/$MEMORY_ID \
    -H 'Content-Type: application/json' \
    -H 'anthropic-version: 2026-10-21' \
    -H 'anthropic-beta: agent-memory-2026-07-22' \
    --aws-sigv4 "aws:amz:$AWS_REGION:aws-external-anthropic" \
    --user "$AWS_ACCESS_KEY_ID:$AWS_SECRET_ACCESS_KEY" \
    -H "x-amz-security-token: $AWS_SESSION_TOKEN" \
    -H "anthropic-workspace-id: $ANTHROPIC_AWS_WORKSPACE_ID" \
    -d '{}'
```

#### Example (Google Cloud, Anthropic managed)

```bash
curl https://claude.googleapis.com/v1/projects/$ANTHROPIC_GOOGLE_CLOUD_PROJECT/locations/global/workspaces/$ANTHROPIC_GOOGLE_CLOUD_WORKSPACE_ID/invoke/v1/memory_stores/$MEMORY_STORE_ID/memories/$MEMORY_ID \
    -H 'Content-Type: application/json' \
    -H 'anthropic-version: 2026-10-21' \
    -H 'anthropic-beta: agent-memory-2026-07-22' \
    -H "Authorization: Bearer $(gcloud auth application-default print-access-token)" \
    -d '{}'
```

### Delete a Memory

**DELETE** `/v1/memory_stores/{memory_store_id}/memories/{memory_id}`

Delete a Memory

#### Path parameters

- `memory_store_id: string`

  The ID of the memory store that holds the memory (`memstore_...`).

- `memory_id: string`

  The ID of the memory to delete (`mem_...`).

#### Query parameters

- `expected_content_sha256: optional string`

  Delete the memory only if its current `content_sha256` equals this value, given as 64 lowercase hexadecimal characters. Omit it to delete unconditionally.

  If the hashes differ, the request fails with HTTP status 409 and nothing is deleted.

#### Headers

- `"anthropic-version": optional string`

  The version of the Claude API you want to use.

  Read more about versioning and our version history [here](https://platform.claude.com/docs/en/api/versioning?sdk=http).

- `"anthropic-beta": optional array of AnthropicBeta`

  This endpoint is in beta: requests must send `agent-memory-2026-07-22` or `managed-agents-2026-04-01` in this header.

  - `string`

  - `"computer-use-2024-10-22"`

  - `"computer-use-2025-01-24"`

  - `"output-128k-2025-02-19"`

  - `"mcp-client-2025-04-04"`

  - `"mcp-client-2025-11-20"`

  - `"dev-full-thinking-2025-05-14"`

  - `"interleaved-thinking-2025-05-14"`

  - `"code-execution-2025-05-22"`

  - `"context-1m-2025-08-07"`

  - `"context-management-2025-06-27"`

  - `"model-context-window-exceeded-2025-08-26"`

  - `"fast-mode-2026-02-01"`

  - `"output-300k-2026-03-24"`

  - `"user-profiles-2026-03-24"`

  - `"user-profiles-2026-08-18"`

  - `"user-profiles-2026-09-04"`

  - `"advisor-tool-2026-03-01"`

  - `"managed-agents-2026-04-01"`

  - `"dreaming-2026-04-21"`

  - `"thinking-token-count-2026-05-13"`

  - `"server-side-fallback-2026-06-01"`

  - `"server-side-fallback-2026-07-01"`

  - `"fallback-credit-2026-06-01"`

  - `"fallback-credit-2026-07-01"`

  - `"agent-memory-2026-07-22"`

  - `"mid-conversation-tool-changes-2026-07-01"`

  - `"compact-2026-01-12"`

  - `"computer-use-2025-11-24"`

  - `"mcp-tunnels-2026-06-22"`

  - `"structured-outputs-2025-11-13"`

  - `"task-budgets-2026-03-13"`

  - `"thinking-display-updates-2026-08-18"`

  - `"mid-conversation-output-config-2026-07-01"`

  - `"thinking-binding-controls-2026-08-01"`

  - `"mid-conversation-system-clear-at-2026-08-21"`

  - `"compact-2026-09-04"`

  - `"inline-tools-2026-09-15"`

  - `"mcp-client-2026-09-15"`

  - `"ce-plugins-2026-09-01"`

  - `"spend-limit-reads-2026-09-26"`

  - `"telemetry-destinations-2026-08-11"`

  - `"webhooks-2026-10-07"`

  - `"admin-user-sign-out-2026-10-08"`

  - `"message-threads-2026-08-12"`

  - `"analytics-usage-cost-2026-08-24"`

  - `"experimental-claude-tag-2026-10-21"`

  - `"admin-ip-allowlist-2026-10-22"`

  - `"ce-claude-code-managed-settings-2026-10-06"`

  - `"ce-connectors-2026-09-16"`

  - `"ce-project-tags-2026-10-09"`

  - `"efs-2026-10-01"`

  - `"google-managed-data-controls-2026-09-01"`

  - `"mcp-client-2026-11-21"`

  - `"platform-efs-attestation-2026-11-05"`

  - `"resumption-2026-10-08"`

  - `"thinking-display-titles-2026-12-01"`

  - `"user-profiles-billing-2026-10-01"`

- `"anthropic-workspace-id": optional string`

  Optional header to select the Workspace for this request. The value is a Workspace ID (for example, `wrkspc_011CZkZaBF1tNoB5wlCeusgy`).

  Only needed for credentials that can act on more than one Workspace. A credential that belongs to a specific Workspace may omit it; if sent, it must match that Workspace.

#### Returns

- `BetaManagedAgentsDeletedMemory object`

  The confirmation that [Delete a Memory](https://platform.claude.com/docs/en/api/beta/memory_stores/memories/delete?sdk=http) returns.

  Deleting a memory doesn't delete its versions. [List Memory Versions](https://platform.claude.com/docs/en/api/beta/memory_stores/memory_versions/list?sdk=http) returns them while they are retained: each version is kept for at least the version retention period after it was written, unless the store itself is deleted.

  See the [memory guide](https://platform.claude.com/docs/en/managed-agents/memory?sdk=http#audit-memory-changes) to learn more about how long versions are kept.

  - `type: "memory_deleted"`

  - `memory_id: string`

    ID of the deleted memory (a `mem_...` value).

  - `id: string`

    **Deprecated**: Use `memory_id` instead.

    ID of the deleted memory (a `mem_...` value).

#### Example

```bash
curl https://api.anthropic.com/v1/memory_stores/$MEMORY_STORE_ID/memories/$MEMORY_ID \
    -X DELETE \
    -H 'anthropic-version: 2026-10-21' \
    -H 'anthropic-beta: agent-memory-2026-07-22' \
    -H "Authorization: Bearer $ANTHROPIC_API_KEY"
```

##### Response (200)

```json
{
  "id": "id",
  "memory_id": "memory_id",
  "type": "memory_deleted"
}
```

#### Example (Claude Platform on AWS)

```bash
curl https://aws-external-anthropic.$AWS_REGION.api.aws/v1/memory_stores/$MEMORY_STORE_ID/memories/$MEMORY_ID \
    -X DELETE \
    -H 'anthropic-version: 2026-10-21' \
    -H 'anthropic-beta: agent-memory-2026-07-22' \
    --aws-sigv4 "aws:amz:$AWS_REGION:aws-external-anthropic" \
    --user "$AWS_ACCESS_KEY_ID:$AWS_SECRET_ACCESS_KEY" \
    -H "x-amz-security-token: $AWS_SESSION_TOKEN" \
    -H "anthropic-workspace-id: $ANTHROPIC_AWS_WORKSPACE_ID"
```

#### Example (Google Cloud, Anthropic managed)

```bash
curl https://claude.googleapis.com/v1/projects/$ANTHROPIC_GOOGLE_CLOUD_PROJECT/locations/global/workspaces/$ANTHROPIC_GOOGLE_CLOUD_WORKSPACE_ID/invoke/v1/memory_stores/$MEMORY_STORE_ID/memories/$MEMORY_ID \
    -X DELETE \
    -H 'anthropic-version: 2026-10-21' \
    -H 'anthropic-beta: agent-memory-2026-07-22' \
    -H "Authorization: Bearer $(gcloud auth application-default print-access-token)"
```

## Memory Stores › Memory Versions

### List Memory Versions

**GET** `/v1/memory_stores/{memory_store_id}/memory_versions`

List Memory Versions

#### Path parameters

- `memory_store_id: string`

  The ID of the memory store whose version history to list (`memstore_...`).

#### Query parameters

- `api_key_id: optional string`

  Return only versions written with the API key that has this ID.

- `"created_at[gte]": optional string`

  Return versions created at or after this time (inclusive).

  format: date-time

- `"created_at[lte]": optional string`

  Return versions created at or before this time (inclusive).

  format: date-time

- `limit: optional number`

  The maximum number of versions to return per page, from 1 to 100. Defaults to 20.

  With `view=full`, a page holds at most 20 versions.

  format: int32, maximum: 100

- `memory_id: optional string`

  Return only versions of the memory with this ID (`mem_...`).

  The filter still works after the memory is deleted. While that memory's versions are retained, the results include the version whose `operation` is `deleted`.

- `operation: optional BetaManagedAgentsMemoryVersionOperation`

  Return only versions that record this kind of change.

  - `"created"`

    The memory was created. The first version in any memory's lineage.

  - `"modified"`

    The memory's `content`, `path`, or both were changed via update. Writes the agent makes through the filesystem mount also appear as `modified`.

  - `"deleted"`

    The memory was deleted. The `content`, `content_size_bytes`, and `content_sha256` fields are `null` on this version. The preceding version, while it is retained, records the deleted content's size and hash.

- `page: optional string`

  The `next_page` value from a previous response, to get the next page. Omit it to get the first page.

- `service_account_id: optional string`

  Return only versions written by the service account with this ID (`svac_...`).

- `session_id: optional string`

  Return only versions written by the session with this ID.

- `view: optional BetaManagedAgentsMemoryView`

  Whether a `memory` or `memory_version` in the response includes its `content`. Defaults to `full` on retrieve operations and to `basic` on list, create, and update operations.

  With `full`, list operations return at most 20 items per page.

  - `"basic"`

    Return the object with `content` set to `null`. The `content_size_bytes` and `content_sha256` fields remain populated, so sync clients can diff without fetching content.

  - `"full"`

    Return the object with `content` populated. On list endpoints, `view=full` caps `limit` at 20.

#### Headers

- `"anthropic-version": optional string`

  The version of the Claude API you want to use.

  Read more about versioning and our version history [here](https://platform.claude.com/docs/en/api/versioning?sdk=http).

- `"anthropic-beta": optional array of AnthropicBeta`

  This endpoint is in beta: requests must send `agent-memory-2026-07-22` or `managed-agents-2026-04-01` in this header.

  - `string`

  - `"computer-use-2024-10-22"`

  - `"computer-use-2025-01-24"`

  - `"output-128k-2025-02-19"`

  - `"mcp-client-2025-04-04"`

  - `"mcp-client-2025-11-20"`

  - `"dev-full-thinking-2025-05-14"`

  - `"interleaved-thinking-2025-05-14"`

  - `"code-execution-2025-05-22"`

  - `"context-1m-2025-08-07"`

  - `"context-management-2025-06-27"`

  - `"model-context-window-exceeded-2025-08-26"`

  - `"fast-mode-2026-02-01"`

  - `"output-300k-2026-03-24"`

  - `"user-profiles-2026-03-24"`

  - `"user-profiles-2026-08-18"`

  - `"user-profiles-2026-09-04"`

  - `"advisor-tool-2026-03-01"`

  - `"managed-agents-2026-04-01"`

  - `"dreaming-2026-04-21"`

  - `"thinking-token-count-2026-05-13"`

  - `"server-side-fallback-2026-06-01"`

  - `"server-side-fallback-2026-07-01"`

  - `"fallback-credit-2026-06-01"`

  - `"fallback-credit-2026-07-01"`

  - `"agent-memory-2026-07-22"`

  - `"mid-conversation-tool-changes-2026-07-01"`

  - `"compact-2026-01-12"`

  - `"computer-use-2025-11-24"`

  - `"mcp-tunnels-2026-06-22"`

  - `"structured-outputs-2025-11-13"`

  - `"task-budgets-2026-03-13"`

  - `"thinking-display-updates-2026-08-18"`

  - `"mid-conversation-output-config-2026-07-01"`

  - `"thinking-binding-controls-2026-08-01"`

  - `"mid-conversation-system-clear-at-2026-08-21"`

  - `"compact-2026-09-04"`

  - `"inline-tools-2026-09-15"`

  - `"mcp-client-2026-09-15"`

  - `"ce-plugins-2026-09-01"`

  - `"spend-limit-reads-2026-09-26"`

  - `"telemetry-destinations-2026-08-11"`

  - `"webhooks-2026-10-07"`

  - `"admin-user-sign-out-2026-10-08"`

  - `"message-threads-2026-08-12"`

  - `"analytics-usage-cost-2026-08-24"`

  - `"experimental-claude-tag-2026-10-21"`

  - `"admin-ip-allowlist-2026-10-22"`

  - `"ce-claude-code-managed-settings-2026-10-06"`

  - `"ce-connectors-2026-09-16"`

  - `"ce-project-tags-2026-10-09"`

  - `"efs-2026-10-01"`

  - `"google-managed-data-controls-2026-09-01"`

  - `"mcp-client-2026-11-21"`

  - `"platform-efs-attestation-2026-11-05"`

  - `"resumption-2026-10-08"`

  - `"thinking-display-titles-2026-12-01"`

  - `"user-profiles-billing-2026-10-01"`

- `"anthropic-workspace-id": optional string`

  Optional header to select the Workspace for this request. The value is a Workspace ID (for example, `wrkspc_011CZkZaBF1tNoB5wlCeusgy`).

  Only needed for credentials that can act on more than one Workspace. A credential that belongs to a specific Workspace may omit it; if sent, it must match that Workspace.

#### Returns

- `data: optional array of BetaManagedAgentsMemoryVersion`

  One page of `memory_version` objects, ordered by `created_at` descending (newest first), with `id` as tiebreak.

  - `type: "memory_version"`

  - `id: string`

    Unique identifier for this version (a `memver_...` value).

  - `created_at: string`

    When this version was written, in RFC 3339 format.

    format: date-time

  - `memory_id: string`

    The ID of the memory that this version belongs to (`mem_...`).

    The ID stays valid after the memory is deleted. Pass it as `memory_id` to [List Memory Versions](https://platform.claude.com/docs/en/api/beta/memory_stores/memory_versions/list?sdk=http) to get the memory's retained versions, including its `deleted` version while the lineage is retained.

  - `memory_store_id: string`

    ID of the memory store this version belongs to (a `memstore_...` value).

  - `operation: BetaManagedAgentsMemoryVersionOperation`

    The kind of mutation this version records: `created`, `modified`, or `deleted`.

    - `"created"`

      The memory was created. The first version in any memory's lineage.

    - `"modified"`

      The memory's `content`, `path`, or both were changed via update. Writes the agent makes through the filesystem mount also appear as `modified`.

    - `"deleted"`

      The memory was deleted. The `content`, `content_size_bytes`, and `content_sha256` fields are `null` on this version. The preceding version, while it is retained, records the deleted content's size and hash.

  - `content: optional string or null`

    The memory's UTF-8 text content as of this version. `null` when `view=basic`, when `operation` is `deleted`, or when `redacted_at` is set.

  - `content_sha256: optional string or null`

    Lowercase hex SHA-256 digest of `content` as of this version (64 characters). `null` when `redacted_at` is set or `operation` is `deleted`. Populated regardless of `view` otherwise.

  - `content_size_bytes: optional number or null`

    Size of `content` in bytes as of this version. `null` when `redacted_at` is set or `operation` is `deleted`. Populated regardless of `view` otherwise.

    format: int32

  - `created_by: optional BetaManagedAgentsActor`

    Who made this change to the memory, or `null` if the author wasn't recorded.

    Redacting the version doesn't change this field. A `session_actor` here is an agent that wrote through the store's mounted filesystem at `/mnt/memory/`. The version doesn't record the API key that created that session. So the author in `created_by` is who made the change, not who is ultimately responsible for it.

    You can [retrieve the session](https://platform.claude.com/docs/en/api/beta/sessions/retrieve?sdk=http) to learn more about where the change came from.

    - `BetaManagedAgentsSessionActor object`

      An agent acting during a session, for example through the session's mounted filesystem. It names the session itself, not the user or API key that started the session.

      - `type: "session_actor"`

      - `session_id: string`

        ID of the session (a `sesn_...` value). Look up the session via [Retrieve a session](https://platform.claude.com/docs/en/api/beta/sessions/retrieve?sdk=http) for further provenance.

        minLength: 1

    - `BetaManagedAgentsAPIActor object`

      A direct caller of the public API, identified by the API key that authenticated the request.

      - `type: "api_actor"`

      - `api_key_id: string`

        ID of the API key (an `apikey_...` value). This identifies the key, not the secret.

        minLength: 1

    - `BetaManagedAgentsUserActor object`

      A human user, for example acting through the Anthropic Console.

      - `type: "user_actor"`

      - `user_id: string`

        ID of the user (a `user_...` value).

        minLength: 1

    - `BetaManagedAgentsServiceAccountActor object`

      A workload authenticated as a service account, for example via Workload Identity Federation.

      - `type: "service_account_actor"`

      - `service_account_id: string`

        ID of the service account (a `svac_...` value).

        minLength: 1

  - `path: optional string or null`

    The memory's path at the time of this write. `null` if and only if `redacted_at` is set.

  - `redacted_at: optional string or null`

    When the version was redacted, in RFC 3339, or `null` if it hasn't been.

    When set, `content`, `path`, `content_size_bytes`, and `content_sha256` are `null`.

    See the [memory guide](https://platform.claude.com/docs/en/managed-agents/memory?sdk=http#redact-a-version) to learn more about redaction.

    format: date-time

  - `redacted_by: optional BetaManagedAgentsActor`

    Who redacted this version, or `null` if it has not been redacted. In practice always an `api_actor`, `user_actor`, or `service_account_actor` (agents do not have a redact capability).

- `next_page: optional string or null`

  The value to pass as `page` to get the next page, or `null` if there are no more results.

#### Example

```bash
curl https://api.anthropic.com/v1/memory_stores/$MEMORY_STORE_ID/memory_versions \
    -H 'anthropic-version: 2026-10-21' \
    -H 'anthropic-beta: agent-memory-2026-07-22' \
    -H "Authorization: Bearer $ANTHROPIC_API_KEY"
```

##### Response (200)

```json
{
  "data": [
    {
      "id": "memver_011CZkZBJq5dWxk9fVLNcPht",
      "created_at": "2026-03-15T10:00:00Z",
      "memory_id": "mem_011CZkZ9X2dpNyB6YbtxvB6e",
      "memory_store_id": "memstore_01Wf3kQ8tZxB2mVr7HcJ4aNd",
      "operation": "created",
      "type": "memory_version",
      "content": null,
      "content_sha256": "ba7936d94c84d948a2232088f78228f175df6a8353b2d5bc9228eee5794a0024",
      "content_size_bytes": 28,
      "created_by": {
        "session_id": "sesn_011CZkZAtmR3yMPDzynEDxu7",
        "type": "session_actor"
      },
      "path": "/preferences/formatting.md",
      "redacted_at": null,
      "redacted_by": {
        "session_id": "x",
        "type": "session_actor"
      }
    }
  ],
  "next_page": "page_MjAyNS0wNS0xNFQwMDowMDowMFo="
}
```

#### Example (Claude Platform on AWS)

```bash
curl https://aws-external-anthropic.$AWS_REGION.api.aws/v1/memory_stores/$MEMORY_STORE_ID/memory_versions \
    -H 'anthropic-version: 2026-10-21' \
    -H 'anthropic-beta: agent-memory-2026-07-22' \
    --aws-sigv4 "aws:amz:$AWS_REGION:aws-external-anthropic" \
    --user "$AWS_ACCESS_KEY_ID:$AWS_SECRET_ACCESS_KEY" \
    -H "x-amz-security-token: $AWS_SESSION_TOKEN" \
    -H "anthropic-workspace-id: $ANTHROPIC_AWS_WORKSPACE_ID"
```

#### Example (Google Cloud, Anthropic managed)

```bash
curl https://claude.googleapis.com/v1/projects/$ANTHROPIC_GOOGLE_CLOUD_PROJECT/locations/global/workspaces/$ANTHROPIC_GOOGLE_CLOUD_WORKSPACE_ID/invoke/v1/memory_stores/$MEMORY_STORE_ID/memory_versions \
    -H 'anthropic-version: 2026-10-21' \
    -H 'anthropic-beta: agent-memory-2026-07-22' \
    -H "Authorization: Bearer $(gcloud auth application-default print-access-token)"
```

### Retrieve a Memory Version

**GET** `/v1/memory_stores/{memory_store_id}/memory_versions/{memory_version_id}`

Retrieve a Memory Version

#### Path parameters

- `memory_store_id: string`

  The ID of the memory store that holds the version (`memstore_...`).

- `memory_version_id: string`

  The ID of the memory version to retrieve (`memver_...`).

#### Query parameters

- `view: optional BetaManagedAgentsMemoryView`

  Whether a `memory` or `memory_version` in the response includes its `content`. Defaults to `full` on retrieve operations and to `basic` on list, create, and update operations.

  With `full`, list operations return at most 20 items per page.

  - `"basic"`

    Return the object with `content` set to `null`. The `content_size_bytes` and `content_sha256` fields remain populated, so sync clients can diff without fetching content.

  - `"full"`

    Return the object with `content` populated. On list endpoints, `view=full` caps `limit` at 20.

#### Headers

- `"anthropic-version": optional string`

  The version of the Claude API you want to use.

  Read more about versioning and our version history [here](https://platform.claude.com/docs/en/api/versioning?sdk=http).

- `"anthropic-beta": optional array of AnthropicBeta`

  This endpoint is in beta: requests must send `agent-memory-2026-07-22` or `managed-agents-2026-04-01` in this header.

  - `string`

  - `"computer-use-2024-10-22"`

  - `"computer-use-2025-01-24"`

  - `"output-128k-2025-02-19"`

  - `"mcp-client-2025-04-04"`

  - `"mcp-client-2025-11-20"`

  - `"dev-full-thinking-2025-05-14"`

  - `"interleaved-thinking-2025-05-14"`

  - `"code-execution-2025-05-22"`

  - `"context-1m-2025-08-07"`

  - `"context-management-2025-06-27"`

  - `"model-context-window-exceeded-2025-08-26"`

  - `"fast-mode-2026-02-01"`

  - `"output-300k-2026-03-24"`

  - `"user-profiles-2026-03-24"`

  - `"user-profiles-2026-08-18"`

  - `"user-profiles-2026-09-04"`

  - `"advisor-tool-2026-03-01"`

  - `"managed-agents-2026-04-01"`

  - `"dreaming-2026-04-21"`

  - `"thinking-token-count-2026-05-13"`

  - `"server-side-fallback-2026-06-01"`

  - `"server-side-fallback-2026-07-01"`

  - `"fallback-credit-2026-06-01"`

  - `"fallback-credit-2026-07-01"`

  - `"agent-memory-2026-07-22"`

  - `"mid-conversation-tool-changes-2026-07-01"`

  - `"compact-2026-01-12"`

  - `"computer-use-2025-11-24"`

  - `"mcp-tunnels-2026-06-22"`

  - `"structured-outputs-2025-11-13"`

  - `"task-budgets-2026-03-13"`

  - `"thinking-display-updates-2026-08-18"`

  - `"mid-conversation-output-config-2026-07-01"`

  - `"thinking-binding-controls-2026-08-01"`

  - `"mid-conversation-system-clear-at-2026-08-21"`

  - `"compact-2026-09-04"`

  - `"inline-tools-2026-09-15"`

  - `"mcp-client-2026-09-15"`

  - `"ce-plugins-2026-09-01"`

  - `"spend-limit-reads-2026-09-26"`

  - `"telemetry-destinations-2026-08-11"`

  - `"webhooks-2026-10-07"`

  - `"admin-user-sign-out-2026-10-08"`

  - `"message-threads-2026-08-12"`

  - `"analytics-usage-cost-2026-08-24"`

  - `"experimental-claude-tag-2026-10-21"`

  - `"admin-ip-allowlist-2026-10-22"`

  - `"ce-claude-code-managed-settings-2026-10-06"`

  - `"ce-connectors-2026-09-16"`

  - `"ce-project-tags-2026-10-09"`

  - `"efs-2026-10-01"`

  - `"google-managed-data-controls-2026-09-01"`

  - `"mcp-client-2026-11-21"`

  - `"platform-efs-attestation-2026-11-05"`

  - `"resumption-2026-10-08"`

  - `"thinking-display-titles-2026-12-01"`

  - `"user-profiles-billing-2026-10-01"`

- `"anthropic-workspace-id": optional string`

  Optional header to select the Workspace for this request. The value is a Workspace ID (for example, `wrkspc_011CZkZaBF1tNoB5wlCeusgy`).

  Only needed for credentials that can act on more than one Workspace. A credential that belongs to a specific Workspace may omit it; if sent, it must match that Workspace.

#### Returns

- `BetaManagedAgentsMemoryVersion object`

  One entry in a memory's history, recording a single change and who made it.

  Every change to a memory adds one version. Only redaction can change a version after that. Versions belong to the memory store and stay after the memory is deleted. Each version is retained for at least the version retention period after it was written, unless the store itself is deleted.

  Retrieving a redacted version succeeds, with `content`, `path`, `content_size_bytes`, and `content_sha256` set to `null`. Check `redacted_at` to find out whether a version was redacted.

  See the [memory guide](https://platform.claude.com/docs/en/managed-agents/memory?sdk=http#audit-memory-changes) to learn more about memory versions.

  - `type: "memory_version"`

  - `id: string`

    Unique identifier for this version (a `memver_...` value).

  - `created_at: string`

    When this version was written, in RFC 3339 format.

    format: date-time

  - `memory_id: string`

    The ID of the memory that this version belongs to (`mem_...`).

    The ID stays valid after the memory is deleted. Pass it as `memory_id` to [List Memory Versions](https://platform.claude.com/docs/en/api/beta/memory_stores/memory_versions/list?sdk=http) to get the memory's retained versions, including its `deleted` version while the lineage is retained.

  - `memory_store_id: string`

    ID of the memory store this version belongs to (a `memstore_...` value).

  - `operation: BetaManagedAgentsMemoryVersionOperation`

    The kind of mutation this version records: `created`, `modified`, or `deleted`.

    - `"created"`

      The memory was created. The first version in any memory's lineage.

    - `"modified"`

      The memory's `content`, `path`, or both were changed via update. Writes the agent makes through the filesystem mount also appear as `modified`.

    - `"deleted"`

      The memory was deleted. The `content`, `content_size_bytes`, and `content_sha256` fields are `null` on this version. The preceding version, while it is retained, records the deleted content's size and hash.

  - `content: optional string or null`

    The memory's UTF-8 text content as of this version. `null` when `view=basic`, when `operation` is `deleted`, or when `redacted_at` is set.

  - `content_sha256: optional string or null`

    Lowercase hex SHA-256 digest of `content` as of this version (64 characters). `null` when `redacted_at` is set or `operation` is `deleted`. Populated regardless of `view` otherwise.

  - `content_size_bytes: optional number or null`

    Size of `content` in bytes as of this version. `null` when `redacted_at` is set or `operation` is `deleted`. Populated regardless of `view` otherwise.

    format: int32

  - `created_by: optional BetaManagedAgentsActor`

    Who made this change to the memory, or `null` if the author wasn't recorded.

    Redacting the version doesn't change this field. A `session_actor` here is an agent that wrote through the store's mounted filesystem at `/mnt/memory/`. The version doesn't record the API key that created that session. So the author in `created_by` is who made the change, not who is ultimately responsible for it.

    You can [retrieve the session](https://platform.claude.com/docs/en/api/beta/sessions/retrieve?sdk=http) to learn more about where the change came from.

    - `BetaManagedAgentsSessionActor object`

      An agent acting during a session, for example through the session's mounted filesystem. It names the session itself, not the user or API key that started the session.

      - `type: "session_actor"`

      - `session_id: string`

        ID of the session (a `sesn_...` value). Look up the session via [Retrieve a session](https://platform.claude.com/docs/en/api/beta/sessions/retrieve?sdk=http) for further provenance.

        minLength: 1

    - `BetaManagedAgentsAPIActor object`

      A direct caller of the public API, identified by the API key that authenticated the request.

      - `type: "api_actor"`

      - `api_key_id: string`

        ID of the API key (an `apikey_...` value). This identifies the key, not the secret.

        minLength: 1

    - `BetaManagedAgentsUserActor object`

      A human user, for example acting through the Anthropic Console.

      - `type: "user_actor"`

      - `user_id: string`

        ID of the user (a `user_...` value).

        minLength: 1

    - `BetaManagedAgentsServiceAccountActor object`

      A workload authenticated as a service account, for example via Workload Identity Federation.

      - `type: "service_account_actor"`

      - `service_account_id: string`

        ID of the service account (a `svac_...` value).

        minLength: 1

  - `path: optional string or null`

    The memory's path at the time of this write. `null` if and only if `redacted_at` is set.

  - `redacted_at: optional string or null`

    When the version was redacted, in RFC 3339, or `null` if it hasn't been.

    When set, `content`, `path`, `content_size_bytes`, and `content_sha256` are `null`.

    See the [memory guide](https://platform.claude.com/docs/en/managed-agents/memory?sdk=http#redact-a-version) to learn more about redaction.

    format: date-time

  - `redacted_by: optional BetaManagedAgentsActor`

    Who redacted this version, or `null` if it has not been redacted. In practice always an `api_actor`, `user_actor`, or `service_account_actor` (agents do not have a redact capability).

#### Example

```bash
curl https://api.anthropic.com/v1/memory_stores/$MEMORY_STORE_ID/memory_versions/$MEMORY_VERSION_ID \
    -H 'anthropic-version: 2026-10-21' \
    -H 'anthropic-beta: agent-memory-2026-07-22' \
    -H "Authorization: Bearer $ANTHROPIC_API_KEY"
```

##### Response (200)

```json
{
  "id": "id",
  "created_at": "2019-12-27T18:11:19.117Z",
  "memory_id": "memory_id",
  "memory_store_id": "memory_store_id",
  "operation": "created",
  "type": "memory_version",
  "content": "content",
  "content_sha256": "content_sha256",
  "content_size_bytes": 0,
  "created_by": {
    "session_id": "x",
    "type": "session_actor"
  },
  "path": "path",
  "redacted_at": "2019-12-27T18:11:19.117Z",
  "redacted_by": {
    "session_id": "x",
    "type": "session_actor"
  }
}
```

#### Example (Claude Platform on AWS)

```bash
curl https://aws-external-anthropic.$AWS_REGION.api.aws/v1/memory_stores/$MEMORY_STORE_ID/memory_versions/$MEMORY_VERSION_ID \
    -H 'anthropic-version: 2026-10-21' \
    -H 'anthropic-beta: agent-memory-2026-07-22' \
    --aws-sigv4 "aws:amz:$AWS_REGION:aws-external-anthropic" \
    --user "$AWS_ACCESS_KEY_ID:$AWS_SECRET_ACCESS_KEY" \
    -H "x-amz-security-token: $AWS_SESSION_TOKEN" \
    -H "anthropic-workspace-id: $ANTHROPIC_AWS_WORKSPACE_ID"
```

#### Example (Google Cloud, Anthropic managed)

```bash
curl https://claude.googleapis.com/v1/projects/$ANTHROPIC_GOOGLE_CLOUD_PROJECT/locations/global/workspaces/$ANTHROPIC_GOOGLE_CLOUD_WORKSPACE_ID/invoke/v1/memory_stores/$MEMORY_STORE_ID/memory_versions/$MEMORY_VERSION_ID \
    -H 'anthropic-version: 2026-10-21' \
    -H 'anthropic-beta: agent-memory-2026-07-22' \
    -H "Authorization: Bearer $(gcloud auth application-default print-access-token)"
```

### Redact a Memory Version

**POST** `/v1/memory_stores/{memory_store_id}/memory_versions/{memory_version_id}/redact`

Redact a Memory Version

#### Path parameters

- `memory_store_id: string`

  The ID of the memory store that holds the version (`memstore_...`).

- `memory_version_id: string`

  The ID of the memory version to redact (`memver_...`).

#### Headers

- `"anthropic-version": optional string`

  The version of the Claude API you want to use.

  Read more about versioning and our version history [here](https://platform.claude.com/docs/en/api/versioning?sdk=http).

- `"anthropic-beta": optional array of AnthropicBeta`

  This endpoint is in beta: requests must send `agent-memory-2026-07-22` or `managed-agents-2026-04-01` in this header.

  - `string`

  - `"computer-use-2024-10-22"`

  - `"computer-use-2025-01-24"`

  - `"output-128k-2025-02-19"`

  - `"mcp-client-2025-04-04"`

  - `"mcp-client-2025-11-20"`

  - `"dev-full-thinking-2025-05-14"`

  - `"interleaved-thinking-2025-05-14"`

  - `"code-execution-2025-05-22"`

  - `"context-1m-2025-08-07"`

  - `"context-management-2025-06-27"`

  - `"model-context-window-exceeded-2025-08-26"`

  - `"fast-mode-2026-02-01"`

  - `"output-300k-2026-03-24"`

  - `"user-profiles-2026-03-24"`

  - `"user-profiles-2026-08-18"`

  - `"user-profiles-2026-09-04"`

  - `"advisor-tool-2026-03-01"`

  - `"managed-agents-2026-04-01"`

  - `"dreaming-2026-04-21"`

  - `"thinking-token-count-2026-05-13"`

  - `"server-side-fallback-2026-06-01"`

  - `"server-side-fallback-2026-07-01"`

  - `"fallback-credit-2026-06-01"`

  - `"fallback-credit-2026-07-01"`

  - `"agent-memory-2026-07-22"`

  - `"mid-conversation-tool-changes-2026-07-01"`

  - `"compact-2026-01-12"`

  - `"computer-use-2025-11-24"`

  - `"mcp-tunnels-2026-06-22"`

  - `"structured-outputs-2025-11-13"`

  - `"task-budgets-2026-03-13"`

  - `"thinking-display-updates-2026-08-18"`

  - `"mid-conversation-output-config-2026-07-01"`

  - `"thinking-binding-controls-2026-08-01"`

  - `"mid-conversation-system-clear-at-2026-08-21"`

  - `"compact-2026-09-04"`

  - `"inline-tools-2026-09-15"`

  - `"mcp-client-2026-09-15"`

  - `"ce-plugins-2026-09-01"`

  - `"spend-limit-reads-2026-09-26"`

  - `"telemetry-destinations-2026-08-11"`

  - `"webhooks-2026-10-07"`

  - `"admin-user-sign-out-2026-10-08"`

  - `"message-threads-2026-08-12"`

  - `"analytics-usage-cost-2026-08-24"`

  - `"experimental-claude-tag-2026-10-21"`

  - `"admin-ip-allowlist-2026-10-22"`

  - `"ce-claude-code-managed-settings-2026-10-06"`

  - `"ce-connectors-2026-09-16"`

  - `"ce-project-tags-2026-10-09"`

  - `"efs-2026-10-01"`

  - `"google-managed-data-controls-2026-09-01"`

  - `"mcp-client-2026-11-21"`

  - `"platform-efs-attestation-2026-11-05"`

  - `"resumption-2026-10-08"`

  - `"thinking-display-titles-2026-12-01"`

  - `"user-profiles-billing-2026-10-01"`

- `"anthropic-workspace-id": optional string`

  Optional header to select the Workspace for this request. The value is a Workspace ID (for example, `wrkspc_011CZkZaBF1tNoB5wlCeusgy`).

  Only needed for credentials that can act on more than one Workspace. A credential that belongs to a specific Workspace may omit it; if sent, it must match that Workspace.

#### Returns

- `BetaManagedAgentsMemoryVersion object`

  One entry in a memory's history, recording a single change and who made it.

  Every change to a memory adds one version. Only redaction can change a version after that. Versions belong to the memory store and stay after the memory is deleted. Each version is retained for at least the version retention period after it was written, unless the store itself is deleted.

  Retrieving a redacted version succeeds, with `content`, `path`, `content_size_bytes`, and `content_sha256` set to `null`. Check `redacted_at` to find out whether a version was redacted.

  See the [memory guide](https://platform.claude.com/docs/en/managed-agents/memory?sdk=http#audit-memory-changes) to learn more about memory versions.

  - `type: "memory_version"`

  - `id: string`

    Unique identifier for this version (a `memver_...` value).

  - `created_at: string`

    When this version was written, in RFC 3339 format.

    format: date-time

  - `memory_id: string`

    The ID of the memory that this version belongs to (`mem_...`).

    The ID stays valid after the memory is deleted. Pass it as `memory_id` to [List Memory Versions](https://platform.claude.com/docs/en/api/beta/memory_stores/memory_versions/list?sdk=http) to get the memory's retained versions, including its `deleted` version while the lineage is retained.

  - `memory_store_id: string`

    ID of the memory store this version belongs to (a `memstore_...` value).

  - `operation: BetaManagedAgentsMemoryVersionOperation`

    The kind of mutation this version records: `created`, `modified`, or `deleted`.

    - `"created"`

      The memory was created. The first version in any memory's lineage.

    - `"modified"`

      The memory's `content`, `path`, or both were changed via update. Writes the agent makes through the filesystem mount also appear as `modified`.

    - `"deleted"`

      The memory was deleted. The `content`, `content_size_bytes`, and `content_sha256` fields are `null` on this version. The preceding version, while it is retained, records the deleted content's size and hash.

  - `content: optional string or null`

    The memory's UTF-8 text content as of this version. `null` when `view=basic`, when `operation` is `deleted`, or when `redacted_at` is set.

  - `content_sha256: optional string or null`

    Lowercase hex SHA-256 digest of `content` as of this version (64 characters). `null` when `redacted_at` is set or `operation` is `deleted`. Populated regardless of `view` otherwise.

  - `content_size_bytes: optional number or null`

    Size of `content` in bytes as of this version. `null` when `redacted_at` is set or `operation` is `deleted`. Populated regardless of `view` otherwise.

    format: int32

  - `created_by: optional BetaManagedAgentsActor`

    Who made this change to the memory, or `null` if the author wasn't recorded.

    Redacting the version doesn't change this field. A `session_actor` here is an agent that wrote through the store's mounted filesystem at `/mnt/memory/`. The version doesn't record the API key that created that session. So the author in `created_by` is who made the change, not who is ultimately responsible for it.

    You can [retrieve the session](https://platform.claude.com/docs/en/api/beta/sessions/retrieve?sdk=http) to learn more about where the change came from.

    - `BetaManagedAgentsSessionActor object`

      An agent acting during a session, for example through the session's mounted filesystem. It names the session itself, not the user or API key that started the session.

      - `type: "session_actor"`

      - `session_id: string`

        ID of the session (a `sesn_...` value). Look up the session via [Retrieve a session](https://platform.claude.com/docs/en/api/beta/sessions/retrieve?sdk=http) for further provenance.

        minLength: 1

    - `BetaManagedAgentsAPIActor object`

      A direct caller of the public API, identified by the API key that authenticated the request.

      - `type: "api_actor"`

      - `api_key_id: string`

        ID of the API key (an `apikey_...` value). This identifies the key, not the secret.

        minLength: 1

    - `BetaManagedAgentsUserActor object`

      A human user, for example acting through the Anthropic Console.

      - `type: "user_actor"`

      - `user_id: string`

        ID of the user (a `user_...` value).

        minLength: 1

    - `BetaManagedAgentsServiceAccountActor object`

      A workload authenticated as a service account, for example via Workload Identity Federation.

      - `type: "service_account_actor"`

      - `service_account_id: string`

        ID of the service account (a `svac_...` value).

        minLength: 1

  - `path: optional string or null`

    The memory's path at the time of this write. `null` if and only if `redacted_at` is set.

  - `redacted_at: optional string or null`

    When the version was redacted, in RFC 3339, or `null` if it hasn't been.

    When set, `content`, `path`, `content_size_bytes`, and `content_sha256` are `null`.

    See the [memory guide](https://platform.claude.com/docs/en/managed-agents/memory?sdk=http#redact-a-version) to learn more about redaction.

    format: date-time

  - `redacted_by: optional BetaManagedAgentsActor`

    Who redacted this version, or `null` if it has not been redacted. In practice always an `api_actor`, `user_actor`, or `service_account_actor` (agents do not have a redact capability).

#### Example

```bash
curl https://api.anthropic.com/v1/memory_stores/$MEMORY_STORE_ID/memory_versions/$MEMORY_VERSION_ID/redact \
    -X POST \
    -H 'Content-Length: 0' \
    -H 'anthropic-version: 2026-10-21' \
    -H 'anthropic-beta: agent-memory-2026-07-22' \
    -H "Authorization: Bearer $ANTHROPIC_API_KEY"
```

##### Response (200)

```json
{
  "id": "id",
  "created_at": "2019-12-27T18:11:19.117Z",
  "memory_id": "memory_id",
  "memory_store_id": "memory_store_id",
  "operation": "created",
  "type": "memory_version",
  "content": "content",
  "content_sha256": "content_sha256",
  "content_size_bytes": 0,
  "created_by": {
    "session_id": "x",
    "type": "session_actor"
  },
  "path": "path",
  "redacted_at": "2019-12-27T18:11:19.117Z",
  "redacted_by": {
    "session_id": "x",
    "type": "session_actor"
  }
}
```

#### Example (Claude Platform on AWS)

```bash
curl https://aws-external-anthropic.$AWS_REGION.api.aws/v1/memory_stores/$MEMORY_STORE_ID/memory_versions/$MEMORY_VERSION_ID/redact \
    -X POST \
    -H 'anthropic-version: 2026-10-21' \
    -H 'anthropic-beta: agent-memory-2026-07-22' \
    --aws-sigv4 "aws:amz:$AWS_REGION:aws-external-anthropic" \
    --user "$AWS_ACCESS_KEY_ID:$AWS_SECRET_ACCESS_KEY" \
    -H "x-amz-security-token: $AWS_SESSION_TOKEN" \
    -H "anthropic-workspace-id: $ANTHROPIC_AWS_WORKSPACE_ID"
```

#### Example (Google Cloud, Anthropic managed)

```bash
curl https://claude.googleapis.com/v1/projects/$ANTHROPIC_GOOGLE_CLOUD_PROJECT/locations/global/workspaces/$ANTHROPIC_GOOGLE_CLOUD_WORKSPACE_ID/invoke/v1/memory_stores/$MEMORY_STORE_ID/memory_versions/$MEMORY_VERSION_ID/redact \
    -X POST \
    -H 'Content-Length: 0' \
    -H 'anthropic-version: 2026-10-21' \
    -H 'anthropic-beta: agent-memory-2026-07-22' \
    -H "Authorization: Bearer $(gcloud auth application-default print-access-token)"
```