---
title: Memory Versions (Amazon Bedrock)
url: https://platform.claude.com/docs/en/api/beta/bedrock/memory_stores/memory_versions
---

# Memory Versions (Amazon Bedrock)

## List Memory Versions

**GET** `/anthropic/v1/memory_stores/{memory_store_id}/memory_versions`

List Memory Versions

### Path parameters

- `memory_store_id: string`

  The ID of the memory store whose version history to list (`memstore_...`).

### Query parameters

- `"created_at[gte]": optional string`

  Return versions created at or after this time (inclusive).

  format: date-time

- `"created_at[lte]": optional string`

  Return versions created at or before this time (inclusive).

  format: date-time

- `created_by_me: optional boolean`

  When true, returns only versions that the caller wrote through the API. Default: false.

- `limit: optional number`

  The maximum number of versions to return per page, from 1 to 100. Defaults to 20. With `view=full`, a page holds at most 20 versions.

  format: int32

- `memory_id: optional string`

  Return only versions of the memory with this ID (`mem_...`). The filter follows renames and still works after the memory is deleted.

- `operation: optional BetaManagedAgentsMemoryVersionOperation`

  Return only versions that record this kind of change.

  - `"created"`

    The memory was created. The first version in any memory's lineage.

  - `"modified"`

    The memory's `content`, `path`, or both were changed via update. Writes the agent makes through the filesystem mount also appear as `modified`.

  - `"deleted"`

    The memory was deleted. The `content`, `content_size_bytes`, and `content_sha256` fields are `null` on this version. The preceding version, while it is retained, records the deleted content's size and hash.

- `page: optional string`

  Opaque pagination cursor from a previous response.

- `session_id: optional string`

  Return only versions that an agent of the session with this ID wrote.

- `session_thread_id: optional string`

  Return only versions that the agent of the thread with this ID wrote.

- `tool_use_id: optional string`

  Return only the version that the tool call with this `agent.tool_use` event ID appended, if it appended one.

- `view: optional BetaManagedAgentsMemoryView`

  Whether a `memory` or `memory_version` in the response includes its `content`. Defaults to `full` on retrieve operations and to `basic` on list, create, and update operations.

  With `full`, list operations return at most 20 items per page.

  - `"basic"`

    Return the object with `content` set to `null`. The `content_size_bytes` and `content_sha256` fields remain populated, so sync clients can diff without fetching content.

  - `"full"`

    Return the object with `content` populated. On list endpoints, `view=full` caps `limit` at 20.

### Headers

- `"anthropic-version": optional string`

  The version of the Claude API you want to use.

  Read more about versioning and our version history [here](https://platform.claude.com/docs/en/api/versioning?sdk=http).

- `"anthropic-beta": optional array of AnthropicBeta`

  This endpoint is in beta: requests must send `managed-agents-2026-04-01` in this header.

  - `string`

  - `"computer-use-2024-10-22"`

  - `"computer-use-2025-01-24"`

  - `"output-128k-2025-02-19"`

  - `"mcp-client-2025-04-04"`

  - `"mcp-client-2025-11-20"`

  - `"dev-full-thinking-2025-05-14"`

  - `"interleaved-thinking-2025-05-14"`

  - `"code-execution-2025-05-22"`

  - `"context-1m-2025-08-07"`

  - `"context-management-2025-06-27"`

  - `"model-context-window-exceeded-2025-08-26"`

  - `"fast-mode-2026-02-01"`

  - `"output-300k-2026-03-24"`

  - `"user-profiles-2026-03-24"`

  - `"user-profiles-2026-08-18"`

  - `"user-profiles-2026-09-04"`

  - `"advisor-tool-2026-03-01"`

  - `"managed-agents-2026-04-01"`

  - `"dreaming-2026-04-21"`

  - `"thinking-token-count-2026-05-13"`

  - `"server-side-fallback-2026-06-01"`

  - `"server-side-fallback-2026-07-01"`

  - `"fallback-credit-2026-06-01"`

  - `"fallback-credit-2026-07-01"`

  - `"agent-memory-2026-07-22"`

  - `"mid-conversation-tool-changes-2026-07-01"`

  - `"compact-2026-01-12"`

  - `"computer-use-2025-11-24"`

  - `"mcp-tunnels-2026-06-22"`

  - `"structured-outputs-2025-11-13"`

  - `"task-budgets-2026-03-13"`

  - `"thinking-display-updates-2026-08-18"`

  - `"mid-conversation-output-config-2026-07-01"`

  - `"thinking-binding-controls-2026-08-01"`

  - `"mid-conversation-system-clear-at-2026-08-21"`

  - `"compact-2026-09-04"`

  - `"inline-tools-2026-09-15"`

  - `"mcp-client-2026-09-15"`

  - `"ce-plugins-2026-09-01"`

  - `"spend-limit-reads-2026-09-26"`

  - `"telemetry-destinations-2026-08-11"`

  - `"webhooks-2026-10-07"`

  - `"admin-user-sign-out-2026-10-08"`

  - `"message-threads-2026-08-12"`

  - `"analytics-usage-cost-2026-08-24"`

  - `"experimental-claude-tag-2026-10-21"`

  - `"admin-ip-allowlist-2026-10-22"`

  - `"ce-claude-code-managed-settings-2026-10-06"`

  - `"ce-connectors-2026-09-16"`

  - `"ce-project-tags-2026-10-09"`

  - `"efs-2026-10-01"`

  - `"google-managed-data-controls-2026-09-01"`

  - `"mcp-client-2026-11-21"`

  - `"platform-efs-attestation-2026-11-05"`

  - `"resumption-2026-10-08"`

  - `"thinking-display-titles-2026-12-01"`

  - `"user-profiles-billing-2026-10-01"`

### Returns

- `data: array of BetaManagedAgentsBedrockMemoryVersion`

  Memory versions on this page, newest first.

  - `type: "memory_version"`

  - `id: string`

    Unique identifier for this version (a `memver_...` value).

    pattern: ^memver_(local_)?[0-9A-Za-z]{24}$

  - `content: string or null`

    The memory's UTF-8 text content as of this version. `null` when `view=basic`, when `operation` is `deleted`, or when redacted.

  - `content_sha256: string or null`

    Lowercase hex SHA-256 digest of `content` as of this version (64 characters). `null` when `operation` is `deleted` or when redacted.

  - `content_size_bytes: number or null`

    Size of `content` in bytes as of this version. `null` when `operation` is `deleted` or when redacted.

    format: int32

  - `created_at: string`

    When this version was written.

    format: date-time

  - `created_by: BetaManagedAgentsBedrockMemoryActor`

    Who made this change to the memory. Redacting the version doesn't change this field.

    - `BetaManagedAgentsBedrockSessionActor object`

      A write that an agent made through a memory tool.

      - `type: "session_actor"`

      - `session_id: string`

        ID of the session (`sesn_...`).

      - `session_thread_id: string`

        ID of the thread whose agent made the call (`sthr_...`).

        pattern: ^sthr_(local_)?01[1-9A-HJ-NP-Za-km-z]{22}$

      - `tool_use_id: string`

        The `id` of the call's `agent.tool_use` event (`sevt_...`).

        pattern: ^sevt_(local_)?01[1-9A-HJ-NP-Za-km-z]{22}$

    - `BetaManagedAgentsPersonActor object`

      A person who signed in through an identity provider.

      - `type: "person_actor"`

      - `issuer: string`

        The person's identity provider.

        maxLength: 512

      - `subject: string`

        The person's subject at that identity provider.

        maxLength: 1024

    - `BetaManagedAgentsRoleActor object`

      An IAM role.

      - `type: "role_actor"`

      - `arn: string`

        The IAM role's ARN.

        maxLength: 768

      - `role_id: string`

        The IAM role's unique ID.

        maxLength: 128

    - `BetaManagedAgentsIAMUserActor object`

      An IAM user.

      - `type: "iam_user_actor"`

      - `arn: string`

        The IAM user's ARN at the time of the request. Renaming the user changes its ARN and not its ID.

        maxLength: 768

      - `iam_user_id: string`

        The IAM user's unique ID.

        maxLength: 128

    - `BetaManagedAgentsRootUserActor object`

      The root user of an AWS account.

      - `type: "root_user_actor"`

      - `arn: string`

        The root user's ARN.

        maxLength: 768

  - `memory_id: string`

    The ID of the memory that this version belongs to (`mem_...`). It stays valid as a filter after the memory is deleted.

    pattern: ^mem_(local_)?[0-9A-Za-z]{24}$

  - `memory_store_id: string`

    ID of the memory store this version belongs to (a `memstore_...` value).

    pattern: ^memstore_(local_)?[0-9A-Za-z]{24}$

  - `operation: BetaManagedAgentsMemoryVersionOperation`

    The kind of change this version records: `created`, `modified`, or `deleted`.

    - `"created"`

      The memory was created. The first version in any memory's lineage.

    - `"modified"`

      The memory's `content`, `path`, or both were changed via update. Writes the agent makes through the filesystem mount also appear as `modified`.

    - `"deleted"`

      The memory was deleted. The `content`, `content_size_bytes`, and `content_sha256` fields are `null` on this version. The preceding version, while it is retained, records the deleted content's size and hash.

  - `path: string or null`

    The memory's path at the time of this write. `null` when redacted.

  - `redacted_at: string or null`

    When the version was redacted, or `null` if it hasn't been.

    format: date-time

  - `redacted_by: BetaManagedAgentsCallerIdentity or null`

    The caller that redacted this version, or `null` if it has not been redacted. Never a session: no memory tool redacts.

    - `BetaManagedAgentsPersonActor object`

      A person who signed in through an identity provider.

    - `BetaManagedAgentsRoleActor object`

      An IAM role.

    - `BetaManagedAgentsIAMUserActor object`

      An IAM user.

    - `BetaManagedAgentsRootUserActor object`

      The root user of an AWS account.

- `next_page: string or null`

  Opaque cursor for the next page, or `null` if there are no more results.

  pattern: ^page_[A-Za-z0-9_-]+$

### Example

```bash
curl https://bedrock.$AWS_REGION.amazonaws.com/anthropic/v1/memory_stores/$MEMORY_STORE_ID/memory_versions \
    -H 'anthropic-version: 2026-10-21' \
    -H 'anthropic-beta: managed-agents-2026-04-01' \
    --aws-sigv4 "aws:amz:$AWS_REGION:bedrock" \
    --user "$AWS_ACCESS_KEY_ID:$AWS_SECRET_ACCESS_KEY" \
    -H "x-amz-security-token: $AWS_SESSION_TOKEN"
```

#### Response (200)

```json
{
  "data": [
    {
      "id": "memver_011CZkZBJq5dWxk9fVLNcPht",
      "content": null,
      "content_sha256": "ba7936d94c84d948a2232088f78228f175df6a8353b2d5bc9228eee5794a0024",
      "content_size_bytes": 28,
      "created_at": "2026-03-15T10:00:00Z",
      "created_by": {
        "session_id": "sesn_011CZkZAtmR3yMPDzynEDxu7",
        "session_thread_id": "sthr_011CZkZVWa6oJjw1rgXZpnBt",
        "tool_use_id": "sevt_011CZkZHLu7fYzm1hXNPeRjv",
        "type": "session_actor"
      },
      "memory_id": "mem_011CZkZ9X2dpNyB6YbtxvB6e",
      "memory_store_id": "memstore_01Wf3kQ8tZxB2mVr7HcJ4aNd",
      "operation": "created",
      "path": "/preferences/formatting.md",
      "redacted_at": null,
      "redacted_by": null,
      "type": "memory_version"
    }
  ],
  "next_page": "page_N"
}
```

## Retrieve a Memory Version

**GET** `/anthropic/v1/memory_stores/{memory_store_id}/memory_versions/{memory_version_id}`

Retrieve a Memory Version

### Path parameters

- `memory_store_id: string`

  The ID of the memory store that holds the version (`memstore_...`).

- `memory_version_id: string`

  The ID of the memory version to retrieve (`memver_...`).

### Query parameters

- `view: optional BetaManagedAgentsMemoryView`

  Whether a `memory` or `memory_version` in the response includes its `content`. Defaults to `full` on retrieve operations and to `basic` on list, create, and update operations.

  With `full`, list operations return at most 20 items per page.

  - `"basic"`

    Return the object with `content` set to `null`. The `content_size_bytes` and `content_sha256` fields remain populated, so sync clients can diff without fetching content.

  - `"full"`

    Return the object with `content` populated. On list endpoints, `view=full` caps `limit` at 20.

### Headers

- `"anthropic-version": optional string`

  The version of the Claude API you want to use.

  Read more about versioning and our version history [here](https://platform.claude.com/docs/en/api/versioning?sdk=http).

- `"anthropic-beta": optional array of AnthropicBeta`

  This endpoint is in beta: requests must send `managed-agents-2026-04-01` in this header.

  - `string`

  - `"computer-use-2024-10-22"`

  - `"computer-use-2025-01-24"`

  - `"output-128k-2025-02-19"`

  - `"mcp-client-2025-04-04"`

  - `"mcp-client-2025-11-20"`

  - `"dev-full-thinking-2025-05-14"`

  - `"interleaved-thinking-2025-05-14"`

  - `"code-execution-2025-05-22"`

  - `"context-1m-2025-08-07"`

  - `"context-management-2025-06-27"`

  - `"model-context-window-exceeded-2025-08-26"`

  - `"fast-mode-2026-02-01"`

  - `"output-300k-2026-03-24"`

  - `"user-profiles-2026-03-24"`

  - `"user-profiles-2026-08-18"`

  - `"user-profiles-2026-09-04"`

  - `"advisor-tool-2026-03-01"`

  - `"managed-agents-2026-04-01"`

  - `"dreaming-2026-04-21"`

  - `"thinking-token-count-2026-05-13"`

  - `"server-side-fallback-2026-06-01"`

  - `"server-side-fallback-2026-07-01"`

  - `"fallback-credit-2026-06-01"`

  - `"fallback-credit-2026-07-01"`

  - `"agent-memory-2026-07-22"`

  - `"mid-conversation-tool-changes-2026-07-01"`

  - `"compact-2026-01-12"`

  - `"computer-use-2025-11-24"`

  - `"mcp-tunnels-2026-06-22"`

  - `"structured-outputs-2025-11-13"`

  - `"task-budgets-2026-03-13"`

  - `"thinking-display-updates-2026-08-18"`

  - `"mid-conversation-output-config-2026-07-01"`

  - `"thinking-binding-controls-2026-08-01"`

  - `"mid-conversation-system-clear-at-2026-08-21"`

  - `"compact-2026-09-04"`

  - `"inline-tools-2026-09-15"`

  - `"mcp-client-2026-09-15"`

  - `"ce-plugins-2026-09-01"`

  - `"spend-limit-reads-2026-09-26"`

  - `"telemetry-destinations-2026-08-11"`

  - `"webhooks-2026-10-07"`

  - `"admin-user-sign-out-2026-10-08"`

  - `"message-threads-2026-08-12"`

  - `"analytics-usage-cost-2026-08-24"`

  - `"experimental-claude-tag-2026-10-21"`

  - `"admin-ip-allowlist-2026-10-22"`

  - `"ce-claude-code-managed-settings-2026-10-06"`

  - `"ce-connectors-2026-09-16"`

  - `"ce-project-tags-2026-10-09"`

  - `"efs-2026-10-01"`

  - `"google-managed-data-controls-2026-09-01"`

  - `"mcp-client-2026-11-21"`

  - `"platform-efs-attestation-2026-11-05"`

  - `"resumption-2026-10-08"`

  - `"thinking-display-titles-2026-12-01"`

  - `"user-profiles-billing-2026-10-01"`

### Returns

- `BetaManagedAgentsBedrockMemoryVersion object`

  One entry in a memory's history on Amazon Bedrock, recording a single change and who made it.

  Every change to a memory adds one version, whether it came through the API or through a memory tool. Retrieving a redacted version succeeds, with `content`, `path`, `content_size_bytes`, and `content_sha256` set to `null`. Check `redacted_at` to find out whether a version was redacted.

  - `type: "memory_version"`

  - `id: string`

    Unique identifier for this version (a `memver_...` value).

    pattern: ^memver_(local_)?[0-9A-Za-z]{24}$

  - `content: string or null`

    The memory's UTF-8 text content as of this version. `null` when `view=basic`, when `operation` is `deleted`, or when redacted.

  - `content_sha256: string or null`

    Lowercase hex SHA-256 digest of `content` as of this version (64 characters). `null` when `operation` is `deleted` or when redacted.

  - `content_size_bytes: number or null`

    Size of `content` in bytes as of this version. `null` when `operation` is `deleted` or when redacted.

    format: int32

  - `created_at: string`

    When this version was written.

    format: date-time

  - `created_by: BetaManagedAgentsBedrockMemoryActor`

    Who made this change to the memory. Redacting the version doesn't change this field.

    - `BetaManagedAgentsBedrockSessionActor object`

      A write that an agent made through a memory tool.

      - `type: "session_actor"`

      - `session_id: string`

        ID of the session (`sesn_...`).

      - `session_thread_id: string`

        ID of the thread whose agent made the call (`sthr_...`).

        pattern: ^sthr_(local_)?01[1-9A-HJ-NP-Za-km-z]{22}$

      - `tool_use_id: string`

        The `id` of the call's `agent.tool_use` event (`sevt_...`).

        pattern: ^sevt_(local_)?01[1-9A-HJ-NP-Za-km-z]{22}$

    - `BetaManagedAgentsPersonActor object`

      A person who signed in through an identity provider.

      - `type: "person_actor"`

      - `issuer: string`

        The person's identity provider.

        maxLength: 512

      - `subject: string`

        The person's subject at that identity provider.

        maxLength: 1024

    - `BetaManagedAgentsRoleActor object`

      An IAM role.

      - `type: "role_actor"`

      - `arn: string`

        The IAM role's ARN.

        maxLength: 768

      - `role_id: string`

        The IAM role's unique ID.

        maxLength: 128

    - `BetaManagedAgentsIAMUserActor object`

      An IAM user.

      - `type: "iam_user_actor"`

      - `arn: string`

        The IAM user's ARN at the time of the request. Renaming the user changes its ARN and not its ID.

        maxLength: 768

      - `iam_user_id: string`

        The IAM user's unique ID.

        maxLength: 128

    - `BetaManagedAgentsRootUserActor object`

      The root user of an AWS account.

      - `type: "root_user_actor"`

      - `arn: string`

        The root user's ARN.

        maxLength: 768

  - `memory_id: string`

    The ID of the memory that this version belongs to (`mem_...`). It stays valid as a filter after the memory is deleted.

    pattern: ^mem_(local_)?[0-9A-Za-z]{24}$

  - `memory_store_id: string`

    ID of the memory store this version belongs to (a `memstore_...` value).

    pattern: ^memstore_(local_)?[0-9A-Za-z]{24}$

  - `operation: BetaManagedAgentsMemoryVersionOperation`

    The kind of change this version records: `created`, `modified`, or `deleted`.

    - `"created"`

      The memory was created. The first version in any memory's lineage.

    - `"modified"`

      The memory's `content`, `path`, or both were changed via update. Writes the agent makes through the filesystem mount also appear as `modified`.

    - `"deleted"`

      The memory was deleted. The `content`, `content_size_bytes`, and `content_sha256` fields are `null` on this version. The preceding version, while it is retained, records the deleted content's size and hash.

  - `path: string or null`

    The memory's path at the time of this write. `null` when redacted.

  - `redacted_at: string or null`

    When the version was redacted, or `null` if it hasn't been.

    format: date-time

  - `redacted_by: BetaManagedAgentsCallerIdentity or null`

    The caller that redacted this version, or `null` if it has not been redacted. Never a session: no memory tool redacts.

    - `BetaManagedAgentsPersonActor object`

      A person who signed in through an identity provider.

    - `BetaManagedAgentsRoleActor object`

      An IAM role.

    - `BetaManagedAgentsIAMUserActor object`

      An IAM user.

    - `BetaManagedAgentsRootUserActor object`

      The root user of an AWS account.

### Example

```bash
curl https://bedrock.$AWS_REGION.amazonaws.com/anthropic/v1/memory_stores/$MEMORY_STORE_ID/memory_versions/$MEMORY_VERSION_ID \
    -H 'anthropic-version: 2026-10-21' \
    -H 'anthropic-beta: managed-agents-2026-04-01' \
    --aws-sigv4 "aws:amz:$AWS_REGION:bedrock" \
    --user "$AWS_ACCESS_KEY_ID:$AWS_SECRET_ACCESS_KEY" \
    -H "x-amz-security-token: $AWS_SESSION_TOKEN"
```

#### Response (200)

```json
{
  "id": "memver_011CZkZBJq5dWxk9fVLNcPht",
  "content": null,
  "content_sha256": "ba7936d94c84d948a2232088f78228f175df6a8353b2d5bc9228eee5794a0024",
  "content_size_bytes": 28,
  "created_at": "2026-03-15T10:00:00Z",
  "created_by": {
    "session_id": "sesn_011CZkZAtmR3yMPDzynEDxu7",
    "session_thread_id": "sthr_011CZkZVWa6oJjw1rgXZpnBt",
    "tool_use_id": "sevt_011CZkZHLu7fYzm1hXNPeRjv",
    "type": "session_actor"
  },
  "memory_id": "mem_011CZkZ9X2dpNyB6YbtxvB6e",
  "memory_store_id": "memstore_01Wf3kQ8tZxB2mVr7HcJ4aNd",
  "operation": "created",
  "path": "/preferences/formatting.md",
  "redacted_at": null,
  "redacted_by": null,
  "type": "memory_version"
}
```

## Redact a Memory Version

**POST** `/anthropic/v1/memory_stores/{memory_store_id}/memory_versions/{memory_version_id}/redact`

Redact a Memory Version

### Path parameters

- `memory_store_id: string`

  The ID of the memory store that holds the version (`memstore_...`).

- `memory_version_id: string`

  The ID of the memory version to redact (`memver_...`).

### Headers

- `"anthropic-version": optional string`

  The version of the Claude API you want to use.

  Read more about versioning and our version history [here](https://platform.claude.com/docs/en/api/versioning?sdk=http).

- `"anthropic-beta": optional array of AnthropicBeta`

  This endpoint is in beta: requests must send `managed-agents-2026-04-01` in this header.

  - `string`

  - `"computer-use-2024-10-22"`

  - `"computer-use-2025-01-24"`

  - `"output-128k-2025-02-19"`

  - `"mcp-client-2025-04-04"`

  - `"mcp-client-2025-11-20"`

  - `"dev-full-thinking-2025-05-14"`

  - `"interleaved-thinking-2025-05-14"`

  - `"code-execution-2025-05-22"`

  - `"context-1m-2025-08-07"`

  - `"context-management-2025-06-27"`

  - `"model-context-window-exceeded-2025-08-26"`

  - `"fast-mode-2026-02-01"`

  - `"output-300k-2026-03-24"`

  - `"user-profiles-2026-03-24"`

  - `"user-profiles-2026-08-18"`

  - `"user-profiles-2026-09-04"`

  - `"advisor-tool-2026-03-01"`

  - `"managed-agents-2026-04-01"`

  - `"dreaming-2026-04-21"`

  - `"thinking-token-count-2026-05-13"`

  - `"server-side-fallback-2026-06-01"`

  - `"server-side-fallback-2026-07-01"`

  - `"fallback-credit-2026-06-01"`

  - `"fallback-credit-2026-07-01"`

  - `"agent-memory-2026-07-22"`

  - `"mid-conversation-tool-changes-2026-07-01"`

  - `"compact-2026-01-12"`

  - `"computer-use-2025-11-24"`

  - `"mcp-tunnels-2026-06-22"`

  - `"structured-outputs-2025-11-13"`

  - `"task-budgets-2026-03-13"`

  - `"thinking-display-updates-2026-08-18"`

  - `"mid-conversation-output-config-2026-07-01"`

  - `"thinking-binding-controls-2026-08-01"`

  - `"mid-conversation-system-clear-at-2026-08-21"`

  - `"compact-2026-09-04"`

  - `"inline-tools-2026-09-15"`

  - `"mcp-client-2026-09-15"`

  - `"ce-plugins-2026-09-01"`

  - `"spend-limit-reads-2026-09-26"`

  - `"telemetry-destinations-2026-08-11"`

  - `"webhooks-2026-10-07"`

  - `"admin-user-sign-out-2026-10-08"`

  - `"message-threads-2026-08-12"`

  - `"analytics-usage-cost-2026-08-24"`

  - `"experimental-claude-tag-2026-10-21"`

  - `"admin-ip-allowlist-2026-10-22"`

  - `"ce-claude-code-managed-settings-2026-10-06"`

  - `"ce-connectors-2026-09-16"`

  - `"ce-project-tags-2026-10-09"`

  - `"efs-2026-10-01"`

  - `"google-managed-data-controls-2026-09-01"`

  - `"mcp-client-2026-11-21"`

  - `"platform-efs-attestation-2026-11-05"`

  - `"resumption-2026-10-08"`

  - `"thinking-display-titles-2026-12-01"`

  - `"user-profiles-billing-2026-10-01"`

### Returns

- `BetaManagedAgentsBedrockMemoryVersion object`

  One entry in a memory's history on Amazon Bedrock, recording a single change and who made it.

  Every change to a memory adds one version, whether it came through the API or through a memory tool. Retrieving a redacted version succeeds, with `content`, `path`, `content_size_bytes`, and `content_sha256` set to `null`. Check `redacted_at` to find out whether a version was redacted.

  - `type: "memory_version"`

  - `id: string`

    Unique identifier for this version (a `memver_...` value).

    pattern: ^memver_(local_)?[0-9A-Za-z]{24}$

  - `content: string or null`

    The memory's UTF-8 text content as of this version. `null` when `view=basic`, when `operation` is `deleted`, or when redacted.

  - `content_sha256: string or null`

    Lowercase hex SHA-256 digest of `content` as of this version (64 characters). `null` when `operation` is `deleted` or when redacted.

  - `content_size_bytes: number or null`

    Size of `content` in bytes as of this version. `null` when `operation` is `deleted` or when redacted.

    format: int32

  - `created_at: string`

    When this version was written.

    format: date-time

  - `created_by: BetaManagedAgentsBedrockMemoryActor`

    Who made this change to the memory. Redacting the version doesn't change this field.

    - `BetaManagedAgentsBedrockSessionActor object`

      A write that an agent made through a memory tool.

      - `type: "session_actor"`

      - `session_id: string`

        ID of the session (`sesn_...`).

      - `session_thread_id: string`

        ID of the thread whose agent made the call (`sthr_...`).

        pattern: ^sthr_(local_)?01[1-9A-HJ-NP-Za-km-z]{22}$

      - `tool_use_id: string`

        The `id` of the call's `agent.tool_use` event (`sevt_...`).

        pattern: ^sevt_(local_)?01[1-9A-HJ-NP-Za-km-z]{22}$

    - `BetaManagedAgentsPersonActor object`

      A person who signed in through an identity provider.

      - `type: "person_actor"`

      - `issuer: string`

        The person's identity provider.

        maxLength: 512

      - `subject: string`

        The person's subject at that identity provider.

        maxLength: 1024

    - `BetaManagedAgentsRoleActor object`

      An IAM role.

      - `type: "role_actor"`

      - `arn: string`

        The IAM role's ARN.

        maxLength: 768

      - `role_id: string`

        The IAM role's unique ID.

        maxLength: 128

    - `BetaManagedAgentsIAMUserActor object`

      An IAM user.

      - `type: "iam_user_actor"`

      - `arn: string`

        The IAM user's ARN at the time of the request. Renaming the user changes its ARN and not its ID.

        maxLength: 768

      - `iam_user_id: string`

        The IAM user's unique ID.

        maxLength: 128

    - `BetaManagedAgentsRootUserActor object`

      The root user of an AWS account.

      - `type: "root_user_actor"`

      - `arn: string`

        The root user's ARN.

        maxLength: 768

  - `memory_id: string`

    The ID of the memory that this version belongs to (`mem_...`). It stays valid as a filter after the memory is deleted.

    pattern: ^mem_(local_)?[0-9A-Za-z]{24}$

  - `memory_store_id: string`

    ID of the memory store this version belongs to (a `memstore_...` value).

    pattern: ^memstore_(local_)?[0-9A-Za-z]{24}$

  - `operation: BetaManagedAgentsMemoryVersionOperation`

    The kind of change this version records: `created`, `modified`, or `deleted`.

    - `"created"`

      The memory was created. The first version in any memory's lineage.

    - `"modified"`

      The memory's `content`, `path`, or both were changed via update. Writes the agent makes through the filesystem mount also appear as `modified`.

    - `"deleted"`

      The memory was deleted. The `content`, `content_size_bytes`, and `content_sha256` fields are `null` on this version. The preceding version, while it is retained, records the deleted content's size and hash.

  - `path: string or null`

    The memory's path at the time of this write. `null` when redacted.

  - `redacted_at: string or null`

    When the version was redacted, or `null` if it hasn't been.

    format: date-time

  - `redacted_by: BetaManagedAgentsCallerIdentity or null`

    The caller that redacted this version, or `null` if it has not been redacted. Never a session: no memory tool redacts.

    - `BetaManagedAgentsPersonActor object`

      A person who signed in through an identity provider.

    - `BetaManagedAgentsRoleActor object`

      An IAM role.

    - `BetaManagedAgentsIAMUserActor object`

      An IAM user.

    - `BetaManagedAgentsRootUserActor object`

      The root user of an AWS account.

### Example

```bash
curl https://bedrock.$AWS_REGION.amazonaws.com/anthropic/v1/memory_stores/$MEMORY_STORE_ID/memory_versions/$MEMORY_VERSION_ID/redact \
    -X POST \
    -H 'anthropic-version: 2026-10-21' \
    -H 'anthropic-beta: managed-agents-2026-04-01' \
    --aws-sigv4 "aws:amz:$AWS_REGION:bedrock" \
    --user "$AWS_ACCESS_KEY_ID:$AWS_SECRET_ACCESS_KEY" \
    -H "x-amz-security-token: $AWS_SESSION_TOKEN"
```

#### Response (200)

```json
{
  "id": "memver_011CZkZBJq5dWxk9fVLNcPht",
  "content": null,
  "content_sha256": "ba7936d94c84d948a2232088f78228f175df6a8353b2d5bc9228eee5794a0024",
  "content_size_bytes": 28,
  "created_at": "2026-03-15T10:00:00Z",
  "created_by": {
    "session_id": "sesn_011CZkZAtmR3yMPDzynEDxu7",
    "session_thread_id": "sthr_011CZkZVWa6oJjw1rgXZpnBt",
    "tool_use_id": "sevt_011CZkZHLu7fYzm1hXNPeRjv",
    "type": "session_actor"
  },
  "memory_id": "mem_011CZkZ9X2dpNyB6YbtxvB6e",
  "memory_store_id": "memstore_01Wf3kQ8tZxB2mVr7HcJ4aNd",
  "operation": "created",
  "path": "/preferences/formatting.md",
  "redacted_at": null,
  "redacted_by": null,
  "type": "memory_version"
}
```

## Domain types

### Beta Managed Agents Bedrock Memory Actor

- `BetaManagedAgentsBedrockMemoryActor = BetaManagedAgentsBedrockSessionActor or BetaManagedAgentsPersonActor or BetaManagedAgentsRoleActor or 2 more`

  Who wrote a memory version. A write through a memory tool is a `session_actor`. A write through the API is the caller, with the fields `created_by` has on a memory store. Treat a `type` you don't know as an unknown writer.

  - `BetaManagedAgentsBedrockSessionActor object`

    A write that an agent made through a memory tool.

    - `type: "session_actor"`

    - `session_id: string`

      ID of the session (`sesn_...`).

    - `session_thread_id: string`

      ID of the thread whose agent made the call (`sthr_...`).

      pattern: ^sthr_(local_)?01[1-9A-HJ-NP-Za-km-z]{22}$

    - `tool_use_id: string`

      The `id` of the call's `agent.tool_use` event (`sevt_...`).

      pattern: ^sevt_(local_)?01[1-9A-HJ-NP-Za-km-z]{22}$

  - `BetaManagedAgentsPersonActor object`

    A person who signed in through an identity provider.

    - `type: "person_actor"`

    - `issuer: string`

      The person's identity provider.

      maxLength: 512

    - `subject: string`

      The person's subject at that identity provider.

      maxLength: 1024

  - `BetaManagedAgentsRoleActor object`

    An IAM role.

    - `type: "role_actor"`

    - `arn: string`

      The IAM role's ARN.

      maxLength: 768

    - `role_id: string`

      The IAM role's unique ID.

      maxLength: 128

  - `BetaManagedAgentsIAMUserActor object`

    An IAM user.

    - `type: "iam_user_actor"`

    - `arn: string`

      The IAM user's ARN at the time of the request. Renaming the user changes its ARN and not its ID.

      maxLength: 768

    - `iam_user_id: string`

      The IAM user's unique ID.

      maxLength: 128

  - `BetaManagedAgentsRootUserActor object`

    The root user of an AWS account.

    - `type: "root_user_actor"`

    - `arn: string`

      The root user's ARN.

      maxLength: 768

### Beta Managed Agents Bedrock Memory Version

- `BetaManagedAgentsBedrockMemoryVersion object`

  One entry in a memory's history on Amazon Bedrock, recording a single change and who made it.

  Every change to a memory adds one version, whether it came through the API or through a memory tool. Retrieving a redacted version succeeds, with `content`, `path`, `content_size_bytes`, and `content_sha256` set to `null`. Check `redacted_at` to find out whether a version was redacted.

  - `type: "memory_version"`

  - `id: string`

    Unique identifier for this version (a `memver_...` value).

    pattern: ^memver_(local_)?[0-9A-Za-z]{24}$

  - `content: string or null`

    The memory's UTF-8 text content as of this version. `null` when `view=basic`, when `operation` is `deleted`, or when redacted.

  - `content_sha256: string or null`

    Lowercase hex SHA-256 digest of `content` as of this version (64 characters). `null` when `operation` is `deleted` or when redacted.

  - `content_size_bytes: number or null`

    Size of `content` in bytes as of this version. `null` when `operation` is `deleted` or when redacted.

    format: int32

  - `created_at: string`

    When this version was written.

    format: date-time

  - `created_by: BetaManagedAgentsBedrockMemoryActor`

    Who made this change to the memory. Redacting the version doesn't change this field.

    - `BetaManagedAgentsBedrockSessionActor object`

      A write that an agent made through a memory tool.

      - `type: "session_actor"`

      - `session_id: string`

        ID of the session (`sesn_...`).

      - `session_thread_id: string`

        ID of the thread whose agent made the call (`sthr_...`).

        pattern: ^sthr_(local_)?01[1-9A-HJ-NP-Za-km-z]{22}$

      - `tool_use_id: string`

        The `id` of the call's `agent.tool_use` event (`sevt_...`).

        pattern: ^sevt_(local_)?01[1-9A-HJ-NP-Za-km-z]{22}$

    - `BetaManagedAgentsPersonActor object`

      A person who signed in through an identity provider.

      - `type: "person_actor"`

      - `issuer: string`

        The person's identity provider.

        maxLength: 512

      - `subject: string`

        The person's subject at that identity provider.

        maxLength: 1024

    - `BetaManagedAgentsRoleActor object`

      An IAM role.

      - `type: "role_actor"`

      - `arn: string`

        The IAM role's ARN.

        maxLength: 768

      - `role_id: string`

        The IAM role's unique ID.

        maxLength: 128

    - `BetaManagedAgentsIAMUserActor object`

      An IAM user.

      - `type: "iam_user_actor"`

      - `arn: string`

        The IAM user's ARN at the time of the request. Renaming the user changes its ARN and not its ID.

        maxLength: 768

      - `iam_user_id: string`

        The IAM user's unique ID.

        maxLength: 128

    - `BetaManagedAgentsRootUserActor object`

      The root user of an AWS account.

      - `type: "root_user_actor"`

      - `arn: string`

        The root user's ARN.

        maxLength: 768

  - `memory_id: string`

    The ID of the memory that this version belongs to (`mem_...`). It stays valid as a filter after the memory is deleted.

    pattern: ^mem_(local_)?[0-9A-Za-z]{24}$

  - `memory_store_id: string`

    ID of the memory store this version belongs to (a `memstore_...` value).

    pattern: ^memstore_(local_)?[0-9A-Za-z]{24}$

  - `operation: BetaManagedAgentsMemoryVersionOperation`

    The kind of change this version records: `created`, `modified`, or `deleted`.

    - `"created"`

      The memory was created. The first version in any memory's lineage.

    - `"modified"`

      The memory's `content`, `path`, or both were changed via update. Writes the agent makes through the filesystem mount also appear as `modified`.

    - `"deleted"`

      The memory was deleted. The `content`, `content_size_bytes`, and `content_sha256` fields are `null` on this version. The preceding version, while it is retained, records the deleted content's size and hash.

  - `path: string or null`

    The memory's path at the time of this write. `null` when redacted.

  - `redacted_at: string or null`

    When the version was redacted, or `null` if it hasn't been.

    format: date-time

  - `redacted_by: BetaManagedAgentsCallerIdentity or null`

    The caller that redacted this version, or `null` if it has not been redacted. Never a session: no memory tool redacts.

    - `BetaManagedAgentsPersonActor object`

      A person who signed in through an identity provider.

    - `BetaManagedAgentsRoleActor object`

      An IAM role.

    - `BetaManagedAgentsIAMUserActor object`

      An IAM user.

    - `BetaManagedAgentsRootUserActor object`

      The root user of an AWS account.

### Beta Managed Agents Bedrock Session Actor

- `BetaManagedAgentsBedrockSessionActor object`

  A write that an agent made through a memory tool.

  - `type: "session_actor"`

  - `session_id: string`

    ID of the session (`sesn_...`).

  - `session_thread_id: string`

    ID of the thread whose agent made the call (`sthr_...`).

    pattern: ^sthr_(local_)?01[1-9A-HJ-NP-Za-km-z]{22}$

  - `tool_use_id: string`

    The `id` of the call's `agent.tool_use` event (`sevt_...`).

    pattern: ^sevt_(local_)?01[1-9A-HJ-NP-Za-km-z]{22}$