---
title: Memory Versions
url: https://platform.claude.com/docs/en/api/beta/memory_stores/memory_versions
---

# Memory Versions

See the [Amazon Bedrock version](/docs/en/api/http/beta/bedrock/memory_stores/memory_versions.md) of this page.

## List Memory Versions

**GET** `/v1/memory_stores/{memory_store_id}/memory_versions`

List Memory Versions

### Path parameters

- `memory_store_id: string`

  The ID of the memory store whose version history to list (`memstore_...`).

### Query parameters

- `api_key_id: optional string`

  Return only versions written with the API key that has this ID.

- `"created_at[gte]": optional string`

  Return versions created at or after this time (inclusive).

  format: date-time

- `"created_at[lte]": optional string`

  Return versions created at or before this time (inclusive).

  format: date-time

- `limit: optional number`

  The maximum number of versions to return per page, from 1 to 100. Defaults to 20.

  With `view=full`, a page holds at most 20 versions.

  format: int32, maximum: 100

- `memory_id: optional string`

  Return only versions of the memory with this ID (`mem_...`).

  The filter still works after the memory is deleted. While that memory's versions are retained, the results include the version whose `operation` is `deleted`.

- `operation: optional BetaManagedAgentsMemoryVersionOperation`

  Return only versions that record this kind of change.

  - `"created"`

    The memory was created. The first version in any memory's lineage.

  - `"modified"`

    The memory's `content`, `path`, or both were changed via update. Writes the agent makes through the filesystem mount also appear as `modified`.

  - `"deleted"`

    The memory was deleted. The `content`, `content_size_bytes`, and `content_sha256` fields are `null` on this version. The preceding version, while it is retained, records the deleted content's size and hash.

- `page: optional string`

  The `next_page` value from a previous response, to get the next page. Omit it to get the first page.

- `service_account_id: optional string`

  Return only versions written by the service account with this ID (`svac_...`).

- `session_id: optional string`

  Return only versions written by the session with this ID.

- `view: optional BetaManagedAgentsMemoryView`

  Whether a `memory` or `memory_version` in the response includes its `content`. Defaults to `full` on retrieve operations and to `basic` on list, create, and update operations.

  With `full`, list operations return at most 20 items per page.

  - `"basic"`

    Return the object with `content` set to `null`. The `content_size_bytes` and `content_sha256` fields remain populated, so sync clients can diff without fetching content.

  - `"full"`

    Return the object with `content` populated. On list endpoints, `view=full` caps `limit` at 20.

### Headers

- `"anthropic-version": optional string`

  The version of the Claude API you want to use.

  Read more about versioning and our version history [here](https://platform.claude.com/docs/en/api/versioning?sdk=http).

- `"anthropic-beta": optional array of AnthropicBeta`

  This endpoint is in beta: requests must send `agent-memory-2026-07-22` or `managed-agents-2026-04-01` in this header.

  - `string`

  - `"computer-use-2024-10-22"`

  - `"computer-use-2025-01-24"`

  - `"output-128k-2025-02-19"`

  - `"mcp-client-2025-04-04"`

  - `"mcp-client-2025-11-20"`

  - `"dev-full-thinking-2025-05-14"`

  - `"interleaved-thinking-2025-05-14"`

  - `"code-execution-2025-05-22"`

  - `"context-1m-2025-08-07"`

  - `"context-management-2025-06-27"`

  - `"model-context-window-exceeded-2025-08-26"`

  - `"fast-mode-2026-02-01"`

  - `"output-300k-2026-03-24"`

  - `"user-profiles-2026-03-24"`

  - `"user-profiles-2026-08-18"`

  - `"user-profiles-2026-09-04"`

  - `"advisor-tool-2026-03-01"`

  - `"managed-agents-2026-04-01"`

  - `"dreaming-2026-04-21"`

  - `"thinking-token-count-2026-05-13"`

  - `"server-side-fallback-2026-06-01"`

  - `"server-side-fallback-2026-07-01"`

  - `"fallback-credit-2026-06-01"`

  - `"fallback-credit-2026-07-01"`

  - `"agent-memory-2026-07-22"`

  - `"mid-conversation-tool-changes-2026-07-01"`

  - `"compact-2026-01-12"`

  - `"computer-use-2025-11-24"`

  - `"mcp-tunnels-2026-06-22"`

  - `"structured-outputs-2025-11-13"`

  - `"task-budgets-2026-03-13"`

  - `"thinking-display-updates-2026-08-18"`

  - `"mid-conversation-output-config-2026-07-01"`

  - `"thinking-binding-controls-2026-08-01"`

  - `"mid-conversation-system-clear-at-2026-08-21"`

  - `"compact-2026-09-04"`

  - `"inline-tools-2026-09-15"`

  - `"mcp-client-2026-09-15"`

  - `"ce-plugins-2026-09-01"`

  - `"spend-limit-reads-2026-09-26"`

  - `"telemetry-destinations-2026-08-11"`

  - `"webhooks-2026-10-07"`

  - `"admin-user-sign-out-2026-10-08"`

  - `"message-threads-2026-08-12"`

  - `"analytics-usage-cost-2026-08-24"`

  - `"experimental-claude-tag-2026-10-21"`

  - `"admin-ip-allowlist-2026-10-22"`

  - `"ce-claude-code-managed-settings-2026-10-06"`

  - `"ce-connectors-2026-09-16"`

  - `"ce-project-tags-2026-10-09"`

  - `"efs-2026-10-01"`

  - `"google-managed-data-controls-2026-09-01"`

  - `"mcp-client-2026-11-21"`

  - `"platform-efs-attestation-2026-11-05"`

  - `"resumption-2026-10-08"`

  - `"thinking-display-titles-2026-12-01"`

  - `"user-profiles-billing-2026-10-01"`

- `"anthropic-workspace-id": optional string`

  Optional header to select the Workspace for this request. The value is a Workspace ID (for example, `wrkspc_011CZkZaBF1tNoB5wlCeusgy`).

  Only needed for credentials that can act on more than one Workspace. A credential that belongs to a specific Workspace may omit it; if sent, it must match that Workspace.

### Returns

- `data: optional array of BetaManagedAgentsMemoryVersion`

  One page of `memory_version` objects, ordered by `created_at` descending (newest first), with `id` as tiebreak.

  - `type: "memory_version"`

  - `id: string`

    Unique identifier for this version (a `memver_...` value).

  - `created_at: string`

    When this version was written, in RFC 3339 format.

    format: date-time

  - `memory_id: string`

    The ID of the memory that this version belongs to (`mem_...`).

    The ID stays valid after the memory is deleted. Pass it as `memory_id` to [List Memory Versions](https://platform.claude.com/docs/en/api/beta/memory_stores/memory_versions/list?sdk=http) to get the memory's retained versions, including its `deleted` version while the lineage is retained.

  - `memory_store_id: string`

    ID of the memory store this version belongs to (a `memstore_...` value).

  - `operation: BetaManagedAgentsMemoryVersionOperation`

    The kind of mutation this version records: `created`, `modified`, or `deleted`.

    - `"created"`

      The memory was created. The first version in any memory's lineage.

    - `"modified"`

      The memory's `content`, `path`, or both were changed via update. Writes the agent makes through the filesystem mount also appear as `modified`.

    - `"deleted"`

      The memory was deleted. The `content`, `content_size_bytes`, and `content_sha256` fields are `null` on this version. The preceding version, while it is retained, records the deleted content's size and hash.

  - `content: optional string or null`

    The memory's UTF-8 text content as of this version. `null` when `view=basic`, when `operation` is `deleted`, or when `redacted_at` is set.

  - `content_sha256: optional string or null`

    Lowercase hex SHA-256 digest of `content` as of this version (64 characters). `null` when `redacted_at` is set or `operation` is `deleted`. Populated regardless of `view` otherwise.

  - `content_size_bytes: optional number or null`

    Size of `content` in bytes as of this version. `null` when `redacted_at` is set or `operation` is `deleted`. Populated regardless of `view` otherwise.

    format: int32

  - `created_by: optional BetaManagedAgentsActor`

    Who made this change to the memory, or `null` if the author wasn't recorded.

    Redacting the version doesn't change this field. A `session_actor` here is an agent that wrote through the store's mounted filesystem at `/mnt/memory/`. The version doesn't record the API key that created that session. So the author in `created_by` is who made the change, not who is ultimately responsible for it.

    You can [retrieve the session](https://platform.claude.com/docs/en/api/beta/sessions/retrieve?sdk=http) to learn more about where the change came from.

    - `BetaManagedAgentsSessionActor object`

      An agent acting during a session, for example through the session's mounted filesystem. It names the session itself, not the user or API key that started the session.

      - `type: "session_actor"`

      - `session_id: string`

        ID of the session (a `sesn_...` value). Look up the session via [Retrieve a session](https://platform.claude.com/docs/en/api/beta/sessions/retrieve?sdk=http) for further provenance.

        minLength: 1

    - `BetaManagedAgentsAPIActor object`

      A direct caller of the public API, identified by the API key that authenticated the request.

      - `type: "api_actor"`

      - `api_key_id: string`

        ID of the API key (an `apikey_...` value). This identifies the key, not the secret.

        minLength: 1

    - `BetaManagedAgentsUserActor object`

      A human user, for example acting through the Anthropic Console.

      - `type: "user_actor"`

      - `user_id: string`

        ID of the user (a `user_...` value).

        minLength: 1

    - `BetaManagedAgentsServiceAccountActor object`

      A workload authenticated as a service account, for example via Workload Identity Federation.

      - `type: "service_account_actor"`

      - `service_account_id: string`

        ID of the service account (a `svac_...` value).

        minLength: 1

  - `path: optional string or null`

    The memory's path at the time of this write. `null` if and only if `redacted_at` is set.

  - `redacted_at: optional string or null`

    When the version was redacted, in RFC 3339, or `null` if it hasn't been.

    When set, `content`, `path`, `content_size_bytes`, and `content_sha256` are `null`.

    See the [memory guide](https://platform.claude.com/docs/en/managed-agents/memory?sdk=http#redact-a-version) to learn more about redaction.

    format: date-time

  - `redacted_by: optional BetaManagedAgentsActor`

    Who redacted this version, or `null` if it has not been redacted. In practice always an `api_actor`, `user_actor`, or `service_account_actor` (agents do not have a redact capability).

- `next_page: optional string or null`

  The value to pass as `page` to get the next page, or `null` if there are no more results.

### Example

```bash
curl https://api.anthropic.com/v1/memory_stores/$MEMORY_STORE_ID/memory_versions \
    -H 'anthropic-version: 2026-10-21' \
    -H 'anthropic-beta: agent-memory-2026-07-22' \
    -H "Authorization: Bearer $ANTHROPIC_API_KEY"
```

#### Response (200)

```json
{
  "data": [
    {
      "id": "memver_011CZkZBJq5dWxk9fVLNcPht",
      "created_at": "2026-03-15T10:00:00Z",
      "memory_id": "mem_011CZkZ9X2dpNyB6YbtxvB6e",
      "memory_store_id": "memstore_01Wf3kQ8tZxB2mVr7HcJ4aNd",
      "operation": "created",
      "type": "memory_version",
      "content": null,
      "content_sha256": "ba7936d94c84d948a2232088f78228f175df6a8353b2d5bc9228eee5794a0024",
      "content_size_bytes": 28,
      "created_by": {
        "session_id": "sesn_011CZkZAtmR3yMPDzynEDxu7",
        "type": "session_actor"
      },
      "path": "/preferences/formatting.md",
      "redacted_at": null,
      "redacted_by": {
        "session_id": "x",
        "type": "session_actor"
      }
    }
  ],
  "next_page": "page_MjAyNS0wNS0xNFQwMDowMDowMFo="
}
```

### Example (Claude Platform on AWS)

```bash
curl https://aws-external-anthropic.$AWS_REGION.api.aws/v1/memory_stores/$MEMORY_STORE_ID/memory_versions \
    -H 'anthropic-version: 2026-10-21' \
    -H 'anthropic-beta: agent-memory-2026-07-22' \
    --aws-sigv4 "aws:amz:$AWS_REGION:aws-external-anthropic" \
    --user "$AWS_ACCESS_KEY_ID:$AWS_SECRET_ACCESS_KEY" \
    -H "x-amz-security-token: $AWS_SESSION_TOKEN" \
    -H "anthropic-workspace-id: $ANTHROPIC_AWS_WORKSPACE_ID"
```

### Example (Google Cloud, Anthropic managed)

```bash
curl https://claude.googleapis.com/v1/projects/$ANTHROPIC_GOOGLE_CLOUD_PROJECT/locations/global/workspaces/$ANTHROPIC_GOOGLE_CLOUD_WORKSPACE_ID/invoke/v1/memory_stores/$MEMORY_STORE_ID/memory_versions \
    -H 'anthropic-version: 2026-10-21' \
    -H 'anthropic-beta: agent-memory-2026-07-22' \
    -H "Authorization: Bearer $(gcloud auth application-default print-access-token)"
```

## Retrieve a Memory Version

**GET** `/v1/memory_stores/{memory_store_id}/memory_versions/{memory_version_id}`

Retrieve a Memory Version

### Path parameters

- `memory_store_id: string`

  The ID of the memory store that holds the version (`memstore_...`).

- `memory_version_id: string`

  The ID of the memory version to retrieve (`memver_...`).

### Query parameters

- `view: optional BetaManagedAgentsMemoryView`

  Whether a `memory` or `memory_version` in the response includes its `content`. Defaults to `full` on retrieve operations and to `basic` on list, create, and update operations.

  With `full`, list operations return at most 20 items per page.

  - `"basic"`

    Return the object with `content` set to `null`. The `content_size_bytes` and `content_sha256` fields remain populated, so sync clients can diff without fetching content.

  - `"full"`

    Return the object with `content` populated. On list endpoints, `view=full` caps `limit` at 20.

### Headers

- `"anthropic-version": optional string`

  The version of the Claude API you want to use.

  Read more about versioning and our version history [here](https://platform.claude.com/docs/en/api/versioning?sdk=http).

- `"anthropic-beta": optional array of AnthropicBeta`

  This endpoint is in beta: requests must send `agent-memory-2026-07-22` or `managed-agents-2026-04-01` in this header.

  - `string`

  - `"computer-use-2024-10-22"`

  - `"computer-use-2025-01-24"`

  - `"output-128k-2025-02-19"`

  - `"mcp-client-2025-04-04"`

  - `"mcp-client-2025-11-20"`

  - `"dev-full-thinking-2025-05-14"`

  - `"interleaved-thinking-2025-05-14"`

  - `"code-execution-2025-05-22"`

  - `"context-1m-2025-08-07"`

  - `"context-management-2025-06-27"`

  - `"model-context-window-exceeded-2025-08-26"`

  - `"fast-mode-2026-02-01"`

  - `"output-300k-2026-03-24"`

  - `"user-profiles-2026-03-24"`

  - `"user-profiles-2026-08-18"`

  - `"user-profiles-2026-09-04"`

  - `"advisor-tool-2026-03-01"`

  - `"managed-agents-2026-04-01"`

  - `"dreaming-2026-04-21"`

  - `"thinking-token-count-2026-05-13"`

  - `"server-side-fallback-2026-06-01"`

  - `"server-side-fallback-2026-07-01"`

  - `"fallback-credit-2026-06-01"`

  - `"fallback-credit-2026-07-01"`

  - `"agent-memory-2026-07-22"`

  - `"mid-conversation-tool-changes-2026-07-01"`

  - `"compact-2026-01-12"`

  - `"computer-use-2025-11-24"`

  - `"mcp-tunnels-2026-06-22"`

  - `"structured-outputs-2025-11-13"`

  - `"task-budgets-2026-03-13"`

  - `"thinking-display-updates-2026-08-18"`

  - `"mid-conversation-output-config-2026-07-01"`

  - `"thinking-binding-controls-2026-08-01"`

  - `"mid-conversation-system-clear-at-2026-08-21"`

  - `"compact-2026-09-04"`

  - `"inline-tools-2026-09-15"`

  - `"mcp-client-2026-09-15"`

  - `"ce-plugins-2026-09-01"`

  - `"spend-limit-reads-2026-09-26"`

  - `"telemetry-destinations-2026-08-11"`

  - `"webhooks-2026-10-07"`

  - `"admin-user-sign-out-2026-10-08"`

  - `"message-threads-2026-08-12"`

  - `"analytics-usage-cost-2026-08-24"`

  - `"experimental-claude-tag-2026-10-21"`

  - `"admin-ip-allowlist-2026-10-22"`

  - `"ce-claude-code-managed-settings-2026-10-06"`

  - `"ce-connectors-2026-09-16"`

  - `"ce-project-tags-2026-10-09"`

  - `"efs-2026-10-01"`

  - `"google-managed-data-controls-2026-09-01"`

  - `"mcp-client-2026-11-21"`

  - `"platform-efs-attestation-2026-11-05"`

  - `"resumption-2026-10-08"`

  - `"thinking-display-titles-2026-12-01"`

  - `"user-profiles-billing-2026-10-01"`

- `"anthropic-workspace-id": optional string`

  Optional header to select the Workspace for this request. The value is a Workspace ID (for example, `wrkspc_011CZkZaBF1tNoB5wlCeusgy`).

  Only needed for credentials that can act on more than one Workspace. A credential that belongs to a specific Workspace may omit it; if sent, it must match that Workspace.

### Returns

- `BetaManagedAgentsMemoryVersion object`

  One entry in a memory's history, recording a single change and who made it.

  Every change to a memory adds one version. Only redaction can change a version after that. Versions belong to the memory store and stay after the memory is deleted. Each version is retained for at least the version retention period after it was written, unless the store itself is deleted.

  Retrieving a redacted version succeeds, with `content`, `path`, `content_size_bytes`, and `content_sha256` set to `null`. Check `redacted_at` to find out whether a version was redacted.

  See the [memory guide](https://platform.claude.com/docs/en/managed-agents/memory?sdk=http#audit-memory-changes) to learn more about memory versions.

  - `type: "memory_version"`

  - `id: string`

    Unique identifier for this version (a `memver_...` value).

  - `created_at: string`

    When this version was written, in RFC 3339 format.

    format: date-time

  - `memory_id: string`

    The ID of the memory that this version belongs to (`mem_...`).

    The ID stays valid after the memory is deleted. Pass it as `memory_id` to [List Memory Versions](https://platform.claude.com/docs/en/api/beta/memory_stores/memory_versions/list?sdk=http) to get the memory's retained versions, including its `deleted` version while the lineage is retained.

  - `memory_store_id: string`

    ID of the memory store this version belongs to (a `memstore_...` value).

  - `operation: BetaManagedAgentsMemoryVersionOperation`

    The kind of mutation this version records: `created`, `modified`, or `deleted`.

    - `"created"`

      The memory was created. The first version in any memory's lineage.

    - `"modified"`

      The memory's `content`, `path`, or both were changed via update. Writes the agent makes through the filesystem mount also appear as `modified`.

    - `"deleted"`

      The memory was deleted. The `content`, `content_size_bytes`, and `content_sha256` fields are `null` on this version. The preceding version, while it is retained, records the deleted content's size and hash.

  - `content: optional string or null`

    The memory's UTF-8 text content as of this version. `null` when `view=basic`, when `operation` is `deleted`, or when `redacted_at` is set.

  - `content_sha256: optional string or null`

    Lowercase hex SHA-256 digest of `content` as of this version (64 characters). `null` when `redacted_at` is set or `operation` is `deleted`. Populated regardless of `view` otherwise.

  - `content_size_bytes: optional number or null`

    Size of `content` in bytes as of this version. `null` when `redacted_at` is set or `operation` is `deleted`. Populated regardless of `view` otherwise.

    format: int32

  - `created_by: optional BetaManagedAgentsActor`

    Who made this change to the memory, or `null` if the author wasn't recorded.

    Redacting the version doesn't change this field. A `session_actor` here is an agent that wrote through the store's mounted filesystem at `/mnt/memory/`. The version doesn't record the API key that created that session. So the author in `created_by` is who made the change, not who is ultimately responsible for it.

    You can [retrieve the session](https://platform.claude.com/docs/en/api/beta/sessions/retrieve?sdk=http) to learn more about where the change came from.

    - `BetaManagedAgentsSessionActor object`

      An agent acting during a session, for example through the session's mounted filesystem. It names the session itself, not the user or API key that started the session.

      - `type: "session_actor"`

      - `session_id: string`

        ID of the session (a `sesn_...` value). Look up the session via [Retrieve a session](https://platform.claude.com/docs/en/api/beta/sessions/retrieve?sdk=http) for further provenance.

        minLength: 1

    - `BetaManagedAgentsAPIActor object`

      A direct caller of the public API, identified by the API key that authenticated the request.

      - `type: "api_actor"`

      - `api_key_id: string`

        ID of the API key (an `apikey_...` value). This identifies the key, not the secret.

        minLength: 1

    - `BetaManagedAgentsUserActor object`

      A human user, for example acting through the Anthropic Console.

      - `type: "user_actor"`

      - `user_id: string`

        ID of the user (a `user_...` value).

        minLength: 1

    - `BetaManagedAgentsServiceAccountActor object`

      A workload authenticated as a service account, for example via Workload Identity Federation.

      - `type: "service_account_actor"`

      - `service_account_id: string`

        ID of the service account (a `svac_...` value).

        minLength: 1

  - `path: optional string or null`

    The memory's path at the time of this write. `null` if and only if `redacted_at` is set.

  - `redacted_at: optional string or null`

    When the version was redacted, in RFC 3339, or `null` if it hasn't been.

    When set, `content`, `path`, `content_size_bytes`, and `content_sha256` are `null`.

    See the [memory guide](https://platform.claude.com/docs/en/managed-agents/memory?sdk=http#redact-a-version) to learn more about redaction.

    format: date-time

  - `redacted_by: optional BetaManagedAgentsActor`

    Who redacted this version, or `null` if it has not been redacted. In practice always an `api_actor`, `user_actor`, or `service_account_actor` (agents do not have a redact capability).

### Example

```bash
curl https://api.anthropic.com/v1/memory_stores/$MEMORY_STORE_ID/memory_versions/$MEMORY_VERSION_ID \
    -H 'anthropic-version: 2026-10-21' \
    -H 'anthropic-beta: agent-memory-2026-07-22' \
    -H "Authorization: Bearer $ANTHROPIC_API_KEY"
```

#### Response (200)

```json
{
  "id": "id",
  "created_at": "2019-12-27T18:11:19.117Z",
  "memory_id": "memory_id",
  "memory_store_id": "memory_store_id",
  "operation": "created",
  "type": "memory_version",
  "content": "content",
  "content_sha256": "content_sha256",
  "content_size_bytes": 0,
  "created_by": {
    "session_id": "x",
    "type": "session_actor"
  },
  "path": "path",
  "redacted_at": "2019-12-27T18:11:19.117Z",
  "redacted_by": {
    "session_id": "x",
    "type": "session_actor"
  }
}
```

### Example (Claude Platform on AWS)

```bash
curl https://aws-external-anthropic.$AWS_REGION.api.aws/v1/memory_stores/$MEMORY_STORE_ID/memory_versions/$MEMORY_VERSION_ID \
    -H 'anthropic-version: 2026-10-21' \
    -H 'anthropic-beta: agent-memory-2026-07-22' \
    --aws-sigv4 "aws:amz:$AWS_REGION:aws-external-anthropic" \
    --user "$AWS_ACCESS_KEY_ID:$AWS_SECRET_ACCESS_KEY" \
    -H "x-amz-security-token: $AWS_SESSION_TOKEN" \
    -H "anthropic-workspace-id: $ANTHROPIC_AWS_WORKSPACE_ID"
```

### Example (Google Cloud, Anthropic managed)

```bash
curl https://claude.googleapis.com/v1/projects/$ANTHROPIC_GOOGLE_CLOUD_PROJECT/locations/global/workspaces/$ANTHROPIC_GOOGLE_CLOUD_WORKSPACE_ID/invoke/v1/memory_stores/$MEMORY_STORE_ID/memory_versions/$MEMORY_VERSION_ID \
    -H 'anthropic-version: 2026-10-21' \
    -H 'anthropic-beta: agent-memory-2026-07-22' \
    -H "Authorization: Bearer $(gcloud auth application-default print-access-token)"
```

## Redact a Memory Version

**POST** `/v1/memory_stores/{memory_store_id}/memory_versions/{memory_version_id}/redact`

Redact a Memory Version

### Path parameters

- `memory_store_id: string`

  The ID of the memory store that holds the version (`memstore_...`).

- `memory_version_id: string`

  The ID of the memory version to redact (`memver_...`).

### Headers

- `"anthropic-version": optional string`

  The version of the Claude API you want to use.

  Read more about versioning and our version history [here](https://platform.claude.com/docs/en/api/versioning?sdk=http).

- `"anthropic-beta": optional array of AnthropicBeta`

  This endpoint is in beta: requests must send `agent-memory-2026-07-22` or `managed-agents-2026-04-01` in this header.

  - `string`

  - `"computer-use-2024-10-22"`

  - `"computer-use-2025-01-24"`

  - `"output-128k-2025-02-19"`

  - `"mcp-client-2025-04-04"`

  - `"mcp-client-2025-11-20"`

  - `"dev-full-thinking-2025-05-14"`

  - `"interleaved-thinking-2025-05-14"`

  - `"code-execution-2025-05-22"`

  - `"context-1m-2025-08-07"`

  - `"context-management-2025-06-27"`

  - `"model-context-window-exceeded-2025-08-26"`

  - `"fast-mode-2026-02-01"`

  - `"output-300k-2026-03-24"`

  - `"user-profiles-2026-03-24"`

  - `"user-profiles-2026-08-18"`

  - `"user-profiles-2026-09-04"`

  - `"advisor-tool-2026-03-01"`

  - `"managed-agents-2026-04-01"`

  - `"dreaming-2026-04-21"`

  - `"thinking-token-count-2026-05-13"`

  - `"server-side-fallback-2026-06-01"`

  - `"server-side-fallback-2026-07-01"`

  - `"fallback-credit-2026-06-01"`

  - `"fallback-credit-2026-07-01"`

  - `"agent-memory-2026-07-22"`

  - `"mid-conversation-tool-changes-2026-07-01"`

  - `"compact-2026-01-12"`

  - `"computer-use-2025-11-24"`

  - `"mcp-tunnels-2026-06-22"`

  - `"structured-outputs-2025-11-13"`

  - `"task-budgets-2026-03-13"`

  - `"thinking-display-updates-2026-08-18"`

  - `"mid-conversation-output-config-2026-07-01"`

  - `"thinking-binding-controls-2026-08-01"`

  - `"mid-conversation-system-clear-at-2026-08-21"`

  - `"compact-2026-09-04"`

  - `"inline-tools-2026-09-15"`

  - `"mcp-client-2026-09-15"`

  - `"ce-plugins-2026-09-01"`

  - `"spend-limit-reads-2026-09-26"`

  - `"telemetry-destinations-2026-08-11"`

  - `"webhooks-2026-10-07"`

  - `"admin-user-sign-out-2026-10-08"`

  - `"message-threads-2026-08-12"`

  - `"analytics-usage-cost-2026-08-24"`

  - `"experimental-claude-tag-2026-10-21"`

  - `"admin-ip-allowlist-2026-10-22"`

  - `"ce-claude-code-managed-settings-2026-10-06"`

  - `"ce-connectors-2026-09-16"`

  - `"ce-project-tags-2026-10-09"`

  - `"efs-2026-10-01"`

  - `"google-managed-data-controls-2026-09-01"`

  - `"mcp-client-2026-11-21"`

  - `"platform-efs-attestation-2026-11-05"`

  - `"resumption-2026-10-08"`

  - `"thinking-display-titles-2026-12-01"`

  - `"user-profiles-billing-2026-10-01"`

- `"anthropic-workspace-id": optional string`

  Optional header to select the Workspace for this request. The value is a Workspace ID (for example, `wrkspc_011CZkZaBF1tNoB5wlCeusgy`).

  Only needed for credentials that can act on more than one Workspace. A credential that belongs to a specific Workspace may omit it; if sent, it must match that Workspace.

### Returns

- `BetaManagedAgentsMemoryVersion object`

  One entry in a memory's history, recording a single change and who made it.

  Every change to a memory adds one version. Only redaction can change a version after that. Versions belong to the memory store and stay after the memory is deleted. Each version is retained for at least the version retention period after it was written, unless the store itself is deleted.

  Retrieving a redacted version succeeds, with `content`, `path`, `content_size_bytes`, and `content_sha256` set to `null`. Check `redacted_at` to find out whether a version was redacted.

  See the [memory guide](https://platform.claude.com/docs/en/managed-agents/memory?sdk=http#audit-memory-changes) to learn more about memory versions.

  - `type: "memory_version"`

  - `id: string`

    Unique identifier for this version (a `memver_...` value).

  - `created_at: string`

    When this version was written, in RFC 3339 format.

    format: date-time

  - `memory_id: string`

    The ID of the memory that this version belongs to (`mem_...`).

    The ID stays valid after the memory is deleted. Pass it as `memory_id` to [List Memory Versions](https://platform.claude.com/docs/en/api/beta/memory_stores/memory_versions/list?sdk=http) to get the memory's retained versions, including its `deleted` version while the lineage is retained.

  - `memory_store_id: string`

    ID of the memory store this version belongs to (a `memstore_...` value).

  - `operation: BetaManagedAgentsMemoryVersionOperation`

    The kind of mutation this version records: `created`, `modified`, or `deleted`.

    - `"created"`

      The memory was created. The first version in any memory's lineage.

    - `"modified"`

      The memory's `content`, `path`, or both were changed via update. Writes the agent makes through the filesystem mount also appear as `modified`.

    - `"deleted"`

      The memory was deleted. The `content`, `content_size_bytes`, and `content_sha256` fields are `null` on this version. The preceding version, while it is retained, records the deleted content's size and hash.

  - `content: optional string or null`

    The memory's UTF-8 text content as of this version. `null` when `view=basic`, when `operation` is `deleted`, or when `redacted_at` is set.

  - `content_sha256: optional string or null`

    Lowercase hex SHA-256 digest of `content` as of this version (64 characters). `null` when `redacted_at` is set or `operation` is `deleted`. Populated regardless of `view` otherwise.

  - `content_size_bytes: optional number or null`

    Size of `content` in bytes as of this version. `null` when `redacted_at` is set or `operation` is `deleted`. Populated regardless of `view` otherwise.

    format: int32

  - `created_by: optional BetaManagedAgentsActor`

    Who made this change to the memory, or `null` if the author wasn't recorded.

    Redacting the version doesn't change this field. A `session_actor` here is an agent that wrote through the store's mounted filesystem at `/mnt/memory/`. The version doesn't record the API key that created that session. So the author in `created_by` is who made the change, not who is ultimately responsible for it.

    You can [retrieve the session](https://platform.claude.com/docs/en/api/beta/sessions/retrieve?sdk=http) to learn more about where the change came from.

    - `BetaManagedAgentsSessionActor object`

      An agent acting during a session, for example through the session's mounted filesystem. It names the session itself, not the user or API key that started the session.

      - `type: "session_actor"`

      - `session_id: string`

        ID of the session (a `sesn_...` value). Look up the session via [Retrieve a session](https://platform.claude.com/docs/en/api/beta/sessions/retrieve?sdk=http) for further provenance.

        minLength: 1

    - `BetaManagedAgentsAPIActor object`

      A direct caller of the public API, identified by the API key that authenticated the request.

      - `type: "api_actor"`

      - `api_key_id: string`

        ID of the API key (an `apikey_...` value). This identifies the key, not the secret.

        minLength: 1

    - `BetaManagedAgentsUserActor object`

      A human user, for example acting through the Anthropic Console.

      - `type: "user_actor"`

      - `user_id: string`

        ID of the user (a `user_...` value).

        minLength: 1

    - `BetaManagedAgentsServiceAccountActor object`

      A workload authenticated as a service account, for example via Workload Identity Federation.

      - `type: "service_account_actor"`

      - `service_account_id: string`

        ID of the service account (a `svac_...` value).

        minLength: 1

  - `path: optional string or null`

    The memory's path at the time of this write. `null` if and only if `redacted_at` is set.

  - `redacted_at: optional string or null`

    When the version was redacted, in RFC 3339, or `null` if it hasn't been.

    When set, `content`, `path`, `content_size_bytes`, and `content_sha256` are `null`.

    See the [memory guide](https://platform.claude.com/docs/en/managed-agents/memory?sdk=http#redact-a-version) to learn more about redaction.

    format: date-time

  - `redacted_by: optional BetaManagedAgentsActor`

    Who redacted this version, or `null` if it has not been redacted. In practice always an `api_actor`, `user_actor`, or `service_account_actor` (agents do not have a redact capability).

### Example

```bash
curl https://api.anthropic.com/v1/memory_stores/$MEMORY_STORE_ID/memory_versions/$MEMORY_VERSION_ID/redact \
    -X POST \
    -H 'Content-Length: 0' \
    -H 'anthropic-version: 2026-10-21' \
    -H 'anthropic-beta: agent-memory-2026-07-22' \
    -H "Authorization: Bearer $ANTHROPIC_API_KEY"
```

#### Response (200)

```json
{
  "id": "id",
  "created_at": "2019-12-27T18:11:19.117Z",
  "memory_id": "memory_id",
  "memory_store_id": "memory_store_id",
  "operation": "created",
  "type": "memory_version",
  "content": "content",
  "content_sha256": "content_sha256",
  "content_size_bytes": 0,
  "created_by": {
    "session_id": "x",
    "type": "session_actor"
  },
  "path": "path",
  "redacted_at": "2019-12-27T18:11:19.117Z",
  "redacted_by": {
    "session_id": "x",
    "type": "session_actor"
  }
}
```

### Example (Claude Platform on AWS)

```bash
curl https://aws-external-anthropic.$AWS_REGION.api.aws/v1/memory_stores/$MEMORY_STORE_ID/memory_versions/$MEMORY_VERSION_ID/redact \
    -X POST \
    -H 'anthropic-version: 2026-10-21' \
    -H 'anthropic-beta: agent-memory-2026-07-22' \
    --aws-sigv4 "aws:amz:$AWS_REGION:aws-external-anthropic" \
    --user "$AWS_ACCESS_KEY_ID:$AWS_SECRET_ACCESS_KEY" \
    -H "x-amz-security-token: $AWS_SESSION_TOKEN" \
    -H "anthropic-workspace-id: $ANTHROPIC_AWS_WORKSPACE_ID"
```

### Example (Google Cloud, Anthropic managed)

```bash
curl https://claude.googleapis.com/v1/projects/$ANTHROPIC_GOOGLE_CLOUD_PROJECT/locations/global/workspaces/$ANTHROPIC_GOOGLE_CLOUD_WORKSPACE_ID/invoke/v1/memory_stores/$MEMORY_STORE_ID/memory_versions/$MEMORY_VERSION_ID/redact \
    -X POST \
    -H 'Content-Length: 0' \
    -H 'anthropic-version: 2026-10-21' \
    -H 'anthropic-beta: agent-memory-2026-07-22' \
    -H "Authorization: Bearer $(gcloud auth application-default print-access-token)"
```

## Domain types

### Beta Managed Agents Actor

- `BetaManagedAgentsActor = BetaManagedAgentsSessionActor or BetaManagedAgentsAPIActor or BetaManagedAgentsUserActor or BetaManagedAgentsServiceAccountActor`

  Identifies who performed an operation. Recorded when the operation happens and not updated afterwards, so the ID may refer to a user, service account, API key, or session that has since been deleted.

  - `BetaManagedAgentsSessionActor object`

    An agent acting during a session, for example through the session's mounted filesystem. It names the session itself, not the user or API key that started the session.

    - `type: "session_actor"`

    - `session_id: string`

      ID of the session (a `sesn_...` value). Look up the session via [Retrieve a session](https://platform.claude.com/docs/en/api/beta/sessions/retrieve?sdk=http) for further provenance.

      minLength: 1

  - `BetaManagedAgentsAPIActor object`

    A direct caller of the public API, identified by the API key that authenticated the request.

    - `type: "api_actor"`

    - `api_key_id: string`

      ID of the API key (an `apikey_...` value). This identifies the key, not the secret.

      minLength: 1

  - `BetaManagedAgentsUserActor object`

    A human user, for example acting through the Anthropic Console.

    - `type: "user_actor"`

    - `user_id: string`

      ID of the user (a `user_...` value).

      minLength: 1

  - `BetaManagedAgentsServiceAccountActor object`

    A workload authenticated as a service account, for example via Workload Identity Federation.

    - `type: "service_account_actor"`

    - `service_account_id: string`

      ID of the service account (a `svac_...` value).

      minLength: 1

### Beta Managed Agents API Actor

- `BetaManagedAgentsAPIActor object`

  A direct caller of the public API, identified by the API key that authenticated the request.

  - `type: "api_actor"`

  - `api_key_id: string`

    ID of the API key (an `apikey_...` value). This identifies the key, not the secret.

    minLength: 1

### Beta Managed Agents Memory Version

- `BetaManagedAgentsMemoryVersion object`

  One entry in a memory's history, recording a single change and who made it.

  Every change to a memory adds one version. Only redaction can change a version after that. Versions belong to the memory store and stay after the memory is deleted. Each version is retained for at least the version retention period after it was written, unless the store itself is deleted.

  Retrieving a redacted version succeeds, with `content`, `path`, `content_size_bytes`, and `content_sha256` set to `null`. Check `redacted_at` to find out whether a version was redacted.

  See the [memory guide](https://platform.claude.com/docs/en/managed-agents/memory?sdk=http#audit-memory-changes) to learn more about memory versions.

  - `type: "memory_version"`

  - `id: string`

    Unique identifier for this version (a `memver_...` value).

  - `created_at: string`

    When this version was written, in RFC 3339 format.

    format: date-time

  - `memory_id: string`

    The ID of the memory that this version belongs to (`mem_...`).

    The ID stays valid after the memory is deleted. Pass it as `memory_id` to [List Memory Versions](https://platform.claude.com/docs/en/api/beta/memory_stores/memory_versions/list?sdk=http) to get the memory's retained versions, including its `deleted` version while the lineage is retained.

  - `memory_store_id: string`

    ID of the memory store this version belongs to (a `memstore_...` value).

  - `operation: BetaManagedAgentsMemoryVersionOperation`

    The kind of mutation this version records: `created`, `modified`, or `deleted`.

    - `"created"`

      The memory was created. The first version in any memory's lineage.

    - `"modified"`

      The memory's `content`, `path`, or both were changed via update. Writes the agent makes through the filesystem mount also appear as `modified`.

    - `"deleted"`

      The memory was deleted. The `content`, `content_size_bytes`, and `content_sha256` fields are `null` on this version. The preceding version, while it is retained, records the deleted content's size and hash.

  - `content: optional string or null`

    The memory's UTF-8 text content as of this version. `null` when `view=basic`, when `operation` is `deleted`, or when `redacted_at` is set.

  - `content_sha256: optional string or null`

    Lowercase hex SHA-256 digest of `content` as of this version (64 characters). `null` when `redacted_at` is set or `operation` is `deleted`. Populated regardless of `view` otherwise.

  - `content_size_bytes: optional number or null`

    Size of `content` in bytes as of this version. `null` when `redacted_at` is set or `operation` is `deleted`. Populated regardless of `view` otherwise.

    format: int32

  - `created_by: optional BetaManagedAgentsActor`

    Who made this change to the memory, or `null` if the author wasn't recorded.

    Redacting the version doesn't change this field. A `session_actor` here is an agent that wrote through the store's mounted filesystem at `/mnt/memory/`. The version doesn't record the API key that created that session. So the author in `created_by` is who made the change, not who is ultimately responsible for it.

    You can [retrieve the session](https://platform.claude.com/docs/en/api/beta/sessions/retrieve?sdk=http) to learn more about where the change came from.

    - `BetaManagedAgentsSessionActor object`

      An agent acting during a session, for example through the session's mounted filesystem. It names the session itself, not the user or API key that started the session.

      - `type: "session_actor"`

      - `session_id: string`

        ID of the session (a `sesn_...` value). Look up the session via [Retrieve a session](https://platform.claude.com/docs/en/api/beta/sessions/retrieve?sdk=http) for further provenance.

        minLength: 1

    - `BetaManagedAgentsAPIActor object`

      A direct caller of the public API, identified by the API key that authenticated the request.

      - `type: "api_actor"`

      - `api_key_id: string`

        ID of the API key (an `apikey_...` value). This identifies the key, not the secret.

        minLength: 1

    - `BetaManagedAgentsUserActor object`

      A human user, for example acting through the Anthropic Console.

      - `type: "user_actor"`

      - `user_id: string`

        ID of the user (a `user_...` value).

        minLength: 1

    - `BetaManagedAgentsServiceAccountActor object`

      A workload authenticated as a service account, for example via Workload Identity Federation.

      - `type: "service_account_actor"`

      - `service_account_id: string`

        ID of the service account (a `svac_...` value).

        minLength: 1

  - `path: optional string or null`

    The memory's path at the time of this write. `null` if and only if `redacted_at` is set.

  - `redacted_at: optional string or null`

    When the version was redacted, in RFC 3339, or `null` if it hasn't been.

    When set, `content`, `path`, `content_size_bytes`, and `content_sha256` are `null`.

    See the [memory guide](https://platform.claude.com/docs/en/managed-agents/memory?sdk=http#redact-a-version) to learn more about redaction.

    format: date-time

  - `redacted_by: optional BetaManagedAgentsActor`

    Who redacted this version, or `null` if it has not been redacted. In practice always an `api_actor`, `user_actor`, or `service_account_actor` (agents do not have a redact capability).

### Beta Managed Agents Memory Version Operation

- `BetaManagedAgentsMemoryVersionOperation = "created" or "modified" or "deleted"`

  The kind of change that a memory version records.

  Every change to a memory adds one version. If you update a memory and nothing changes, the memory doesn't get a new version.

  - `"created"`

    The memory was created. The first version in any memory's lineage.

  - `"modified"`

    The memory's `content`, `path`, or both were changed via update. Writes the agent makes through the filesystem mount also appear as `modified`.

  - `"deleted"`

    The memory was deleted. The `content`, `content_size_bytes`, and `content_sha256` fields are `null` on this version. The preceding version, while it is retained, records the deleted content's size and hash.

### Beta Managed Agents Service Account Actor

- `BetaManagedAgentsServiceAccountActor object`

  A workload authenticated as a service account, for example via Workload Identity Federation.

  - `type: "service_account_actor"`

  - `service_account_id: string`

    ID of the service account (a `svac_...` value).

    minLength: 1

### Beta Managed Agents Session Actor

- `BetaManagedAgentsSessionActor object`

  An agent acting during a session, for example through the session's mounted filesystem. It names the session itself, not the user or API key that started the session.

  - `type: "session_actor"`

  - `session_id: string`

    ID of the session (a `sesn_...` value). Look up the session via [Retrieve a session](https://platform.claude.com/docs/en/api/beta/sessions/retrieve?sdk=http) for further provenance.

    minLength: 1

### Beta Managed Agents User Actor

- `BetaManagedAgentsUserActor object`

  A human user, for example acting through the Anthropic Console.

  - `type: "user_actor"`

  - `user_id: string`

    ID of the user (a `user_...` value).

    minLength: 1