---
title: Messages
url: https://platform.claude.com/docs/en/api/beta/messages
---

# Messages

## Create a Message

**POST** `/v1/messages`

Send a structured list of input messages with text and/or image content, and the model will generate the next message in the conversation.

The Messages API can be used for either single queries or stateless multi-turn conversations.

Learn more about the Messages API in our [user guide](https://platform.claude.com/docs/en/get-started?sdk=http)

### Headers

- `"anthropic-version": optional string`

  The version of the Claude API you want to use.

  Read more about versioning and our version history [here](https://platform.claude.com/docs/en/api/versioning?sdk=http).

- `"anthropic-beta": optional array of AnthropicBeta`

  Optional header to specify the beta version(s) you want to use.

  - `string`

  - `"computer-use-2024-10-22"`

  - `"computer-use-2025-01-24"`

  - `"output-128k-2025-02-19"`

  - `"mcp-client-2025-04-04"`

  - `"mcp-client-2025-11-20"`

  - `"dev-full-thinking-2025-05-14"`

  - `"interleaved-thinking-2025-05-14"`

  - `"code-execution-2025-05-22"`

  - `"context-1m-2025-08-07"`

  - `"context-management-2025-06-27"`

  - `"model-context-window-exceeded-2025-08-26"`

  - `"fast-mode-2026-02-01"`

  - `"output-300k-2026-03-24"`

  - `"user-profiles-2026-03-24"`

  - `"user-profiles-2026-08-18"`

  - `"user-profiles-2026-09-04"`

  - `"advisor-tool-2026-03-01"`

  - `"managed-agents-2026-04-01"`

  - `"dreaming-2026-04-21"`

  - `"thinking-token-count-2026-05-13"`

  - `"server-side-fallback-2026-06-01"`

  - `"server-side-fallback-2026-07-01"`

  - `"fallback-credit-2026-06-01"`

  - `"fallback-credit-2026-07-01"`

  - `"agent-memory-2026-07-22"`

  - `"mid-conversation-tool-changes-2026-07-01"`

  - `"compact-2026-01-12"`

  - `"computer-use-2025-11-24"`

  - `"mcp-tunnels-2026-06-22"`

  - `"structured-outputs-2025-11-13"`

  - `"task-budgets-2026-03-13"`

  - `"thinking-display-updates-2026-08-18"`

  - `"mid-conversation-output-config-2026-07-01"`

  - `"thinking-binding-controls-2026-08-01"`

  - `"mid-conversation-system-clear-at-2026-08-21"`

  - `"compact-2026-09-04"`

  - `"inline-tools-2026-09-15"`

  - `"mcp-client-2026-09-15"`

  - `"ce-plugins-2026-09-01"`

  - `"spend-limit-reads-2026-09-26"`

  - `"telemetry-destinations-2026-08-11"`

  - `"webhooks-2026-10-07"`

  - `"admin-user-sign-out-2026-10-08"`

  - `"message-threads-2026-08-12"`

  - `"analytics-usage-cost-2026-08-24"`

  - `"experimental-claude-tag-2026-10-21"`

  - `"admin-ip-allowlist-2026-10-22"`

  - `"ce-claude-code-managed-settings-2026-10-06"`

  - `"ce-connectors-2026-09-16"`

  - `"ce-project-tags-2026-10-09"`

  - `"efs-2026-10-01"`

  - `"google-managed-data-controls-2026-09-01"`

  - `"mcp-client-2026-11-21"`

  - `"platform-efs-attestation-2026-11-05"`

  - `"resumption-2026-10-08"`

  - `"thinking-display-titles-2026-12-01"`

  - `"user-profiles-billing-2026-10-01"`

- `"anthropic-user-profile-id": optional string`

  The user profile ID to attribute this request to. Use when acting on behalf of a party other than your organization.

- `"anthropic-workspace-id": optional string`

  Optional header to select the Workspace for this request. The value is a Workspace ID (for example, `wrkspc_011CZkZaBF1tNoB5wlCeusgy`).

  Only needed for credentials that can act on more than one Workspace. A credential that belongs to a specific Workspace may omit it; if sent, it must match that Workspace.

### Body parameters

- `max_tokens: number`

  The maximum number of tokens to generate before stopping.

  Note that our models may stop _before_ reaching this maximum. The limit applies to each call to the requested model. A request that uses server tools can call the model more than once, so `usage.output_tokens` can exceed `max_tokens`.

  Set to `0` to populate the [prompt cache](https://platform.claude.com/docs/en/build-with-claude/prompt-caching?sdk=http#pre-warming-the-cache) without generating a response.

  Different models have different maximum values for this parameter.  See [models](https://platform.claude.com/docs/en/about-claude/models/overview?sdk=http) for details.

  minimum: 0

- `messages: array of BetaMessageParam`

  Input messages.

  Our models are trained to operate on alternating `user` and `assistant` conversational turns. When creating a new `Message`, you specify the prior conversational turns with the `messages` parameter, and the model then generates the next `Message` in the conversation. Consecutive `user` or `assistant` turns in your request will be combined into a single turn.

  Each input message must be an object with a `role` and `content`. You can specify a single `user`-role message, or you can include multiple `user` and `assistant` messages.

  If the final message uses the `assistant` role, the response content will continue immediately from the content in that message. This can be used to constrain part of the model's response. This is called prefill. On models that don't support prefill, creating a message that ends with a partial `assistant` response returns a 400 error. See [Prefill not supported](https://platform.claude.com/docs/en/api/errors?sdk=http#prefill-not-supported).

  Example with a single `user` message:

  ```json
  [{"role": "user", "content": "Hello, Claude"}]
  ```

  Example with multiple conversational turns:

  ```json
  [
    {"role": "user", "content": "Hello there."},
    {"role": "assistant", "content": "Hi, I'm Claude. How can I help you?"},
    {"role": "user", "content": "Can you explain LLMs in plain English?"},
  ]
  ```

  Example with a partially-filled response from Claude, for models that support prefill:

  ```json
  [
    {"role": "user", "content": "What's the Greek name for Sun? (A) Sol (B) Helios (C) Sun"},
    {"role": "assistant", "content": "The best answer is ("},
  ]
  ```

  Each input message `content` may be either a single `string` or an array of content blocks, where each block has a specific `type`. Using a `string` for `content` is shorthand for an array of one content block of type `"text"`. The following input messages are equivalent:

  ```json
  {"role": "user", "content": "Hello, Claude"}
  ```

  ```json
  {"role": "user", "content": [{"type": "text", "text": "Hello, Claude"}]}
  ```

  See [input examples](https://platform.claude.com/docs/en/build-with-claude/working-with-messages?sdk=http).

  Note that if you want to include a [system prompt](https://platform.claude.com/docs/en/build-with-claude/prompt-engineering/claude-prompting-best-practices?sdk=http#give-claude-a-role), you can use the top-level `system` parameter.

  There is a limit of 100,000 messages in a single request.

  - `BetaUserMessageParam object`

    - `content: BetaMessageContentParam`

      - `string`

      - `array of BetaContentBlockParam`

        - `BetaTextBlockParam object`

          - `type: "text"`

          - `text: string`

            minLength: 1

          - `cache_control: optional BetaCacheControlEphemeral or null`

            Create a cache control breakpoint at this content block.

            - `type: "ephemeral"`

            - `ttl: optional "5m" or "1h"`

              The time-to-live for the cache control breakpoint.

              This may be one the following values:

              - `5m`: 5 minutes
              - `1h`: 1 hour

              Defaults to `5m`. See [prompt caching pricing](https://platform.claude.com/docs/en/build-with-claude/prompt-caching?sdk=http) for details.

              - `"5m"`

              - `"1h"`

          - `citations: optional array of BetaTextCitationParam or null`

            - `BetaCitationCharLocationParam object`

              - `type: "char_location"`

              - `cited_text: string`

              - `document_index: number`

                minimum: 0

              - `document_title: string or null`

                minLength: 1, maxLength: 500

              - `end_char_index: number`

              - `start_char_index: number`

                minimum: 0

            - `BetaCitationPageLocationParam object`

              - `type: "page_location"`

              - `cited_text: string`

              - `document_index: number`

                minimum: 0

              - `document_title: string or null`

                minLength: 1, maxLength: 500

              - `end_page_number: number`

              - `start_page_number: number`

                minimum: 1

            - `BetaCitationContentBlockLocationParam object`

              - `type: "content_block_location"`

              - `cited_text: string`

                The full text of the cited block range, concatenated.

                Always equals the contents of `content[start_block_index:end_block_index]` joined together. The text block is the minimal citable unit; this field is never a substring of a single block. Not counted toward output tokens, and not counted toward input tokens when sent back in subsequent turns.

              - `document_index: number`

                minimum: 0

              - `document_title: string or null`

                minLength: 1, maxLength: 500

              - `end_block_index: number`

                Exclusive 0-based end index of the cited block range in the source's `content` array.

                Always greater than `start_block_index`; a single-block citation has `end_block_index = start_block_index + 1`.

              - `start_block_index: number`

                0-based index of the first cited block in the source's `content` array.

                minimum: 0

            - `BetaCitationWebSearchResultLocationParam object`

              - `type: "web_search_result_location"`

              - `cited_text: string`

              - `encrypted_index: string`

              - `title: string or null`

                minLength: 1, maxLength: 512

              - `url: string`

                minLength: 1

            - `BetaCitationSearchResultLocationParam object`

              - `type: "search_result_location"`

              - `cited_text: string`

                The full text of the cited block range, concatenated.

                Always equals the contents of `content[start_block_index:end_block_index]` joined together. The text block is the minimal citable unit; this field is never a substring of a single block. Not counted toward output tokens, and not counted toward input tokens when sent back in subsequent turns.

              - `end_block_index: number`

                Exclusive 0-based end index of the cited block range in the source's `content` array.

                Always greater than `start_block_index`; a single-block citation has `end_block_index = start_block_index + 1`.

              - `search_result_index: number`

                0-based index of the cited search result among all `search_result` content blocks in the request, in the order they appear across messages and tool results.

                Counted separately from `document_index`; server-side web search results are not included in this count.

                minimum: 0

              - `source: string`

              - `start_block_index: number`

                0-based index of the first cited block in the source's `content` array.

                minimum: 0

              - `title: string or null`

        - `BetaImageBlockParam object`

          - `type: "image"`

          - `source: BetaBase64ImageSource or BetaURLImageSource or BetaFileImageSource`

            - `BetaBase64ImageSource object`

              - `type: "base64"`

              - `data: string`

                format: byte

              - `media_type: "image/jpeg" or "image/png" or "image/gif" or "image/webp"`

                - `"image/jpeg"`

                - `"image/png"`

                - `"image/gif"`

                - `"image/webp"`

            - `BetaURLImageSource object`

              - `type: "url"`

              - `url: string`

            - `BetaFileImageSource object`

              - `type: "file"`

              - `file_id: string`

          - `cache_control: optional BetaCacheControlEphemeral or null`

            Create a cache control breakpoint at this content block.

          - `transformations: optional BetaImageTransformationsParam or null`

            Configures the transformations the server applies to this image before the model observes it. Each key names a condition the server transforms images for; its value selects the transformation applied. Omitted keys keep their default behavior, and an empty object is equivalent to omitting the field.

            - `oversized_image: optional "downsize" or "error"`

              What the server does when this image exceeds the model's maximum image size. `"downsize"` (the default) scales the image down to fit, which changes the dimensions the model observes without telling you. `"error"` instead rejects the request with a 400 error naming the image's dimensions and the largest dimensions that fit, so you can scale the image deliberately — your image is never silently scaled down.

              - `"downsize"`

              - `"error"`

        - `BetaRequestDocumentBlock object`

          - `type: "document"`

          - `source: BetaBase64PDFSource or BetaPlainTextSource or BetaContentBlockSource or 2 more`

            - `BetaBase64PDFSource object`

              - `type: "base64"`

              - `data: string`

                format: byte

              - `media_type: "application/pdf"`

            - `BetaPlainTextSource object`

              - `type: "text"`

              - `data: string`

              - `media_type: "text/plain"`

            - `BetaContentBlockSource object`

              - `type: "content"`

              - `content: string or array of BetaContentBlockSourceContent`

                - `string`

                - `BetaContentBlockSourceContent = array of BetaContentBlockSourceContent`

                  - `BetaTextBlockParam object`

                  - `BetaImageBlockParam object`

            - `BetaURLPDFSource object`

              - `type: "url"`

              - `url: string`

            - `BetaFileDocumentSource object`

              - `type: "file"`

              - `file_id: string`

          - `cache_control: optional BetaCacheControlEphemeral or null`

            Create a cache control breakpoint at this content block.

          - `citations: optional BetaCitationsConfigParam or null`

            - `enabled: optional boolean`

          - `context: optional string or null`

            minLength: 1

          - `title: optional string or null`

            minLength: 1, maxLength: 500

        - `BetaSearchResultBlockParam object`

          - `type: "search_result"`

          - `content: array of BetaTextBlockParam`

            - `type: "text"`

            - `text: string`

              minLength: 1

            - `cache_control: optional BetaCacheControlEphemeral or null`

              Create a cache control breakpoint at this content block.

            - `citations: optional array of BetaTextCitationParam or null`

          - `source: string`

          - `title: string`

          - `cache_control: optional BetaCacheControlEphemeral or null`

            Create a cache control breakpoint at this content block.

          - `citations: optional BetaCitationsConfigParam`

        - `BetaThinkingBlockParam object`

          - `type: "thinking"`

          - `signature: string`

            The `signature` value of this thinking block, exactly as returned by the API in a previous response. Used to verify that the block was generated by Claude.

            Thinking blocks must be passed back unmodified and in their original order; a modified block results in a 400 `invalid_request_error`.

          - `thinking: string`

            The `thinking` text of this block as returned by the API.

        - `BetaRedactedThinkingBlockParam object`

          - `type: "redacted_thinking"`

          - `data: string`

            The `data` value of this redacted thinking block, exactly as returned by the API in a previous response. Opaque and encrypted; pass it back unchanged.

        - `BetaToolUseBlockParam object`

          - `type: "tool_use"`

          - `id: string`

            pattern: ^[a-zA-Z0-9_-]+$

          - `input: map[unknown]`

          - `name: string`

            minLength: 1, maxLength: 200

          - `cache_control: optional BetaCacheControlEphemeral or null`

            Create a cache control breakpoint at this content block.

          - `caller: optional BetaDirectCaller or BetaServerToolCaller or BetaServerToolCaller20260120`

            - `BetaDirectCaller object`

              Tool invocation directly from the model.

              - `type: "direct"`

            - `BetaServerToolCaller object`

              Tool invocation generated by a server-side tool.

              - `type: "code_execution_20250825"`

              - `tool_id: string`

                pattern: ^srvtoolu_[a-zA-Z0-9_]+$

            - `BetaServerToolCaller20260120 object`

              - `type: "code_execution_20260120"`

              - `tool_id: string`

                pattern: ^srvtoolu_[a-zA-Z0-9_]+$

          - `toolset_name: optional string or null`

            For a toolset member tool_use, the toolset family this member belongs to.

            minLength: 1, maxLength: 64, pattern: ^[a-zA-Z0-9_-]+$

        - `BetaToolResultBlockParam object`

          - `type: "tool_result"`

          - `tool_use_id: string`

            pattern: ^[a-zA-Z0-9_-]+$

          - `cache_control: optional BetaCacheControlEphemeral or null`

            Create a cache control breakpoint at this content block.

          - `content: optional string or array of BetaTextBlockParam or BetaImageBlockParam or BetaSearchResultBlockParam or 3 more`

            - `string`

            - `array of BetaTextBlockParam or BetaImageBlockParam or BetaSearchResultBlockParam or 3 more`

              - `BetaTextBlockParam object`

              - `BetaImageBlockParam object`

              - `BetaSearchResultBlockParam object`

              - `BetaRequestDocumentBlock object`

              - `BetaToolReferenceBlockParam object`

                Tool reference block that can be included in tool_result content.

                - `type: "tool_reference"`

                - `tool_name: string`

                  minLength: 1, maxLength: 256, pattern: ^[a-zA-Z0-9_-]{1,256}$

                - `cache_control: optional BetaCacheControlEphemeral or null`

                  Create a cache control breakpoint at this content block.

              - `BetaBrowserStateBlockParam object`

                The caller's browser state after a browser toolset member call —
                the full inventory of open tabs, which tab is active, and any side
                effects (tabs opened, download state changes) the call produced.

                At most one per `tool_result`, only on a non-error result answering a
                browser toolset member `tool_use`. The server renders the
                model-visible text from it; the model never sees the raw fields.

                - `type: "browser_state"`

                - `tabs: array of BetaBrowserStateTabEntry`

                  All tabs open in the browser after this call — the full inventory, not a delta. May be empty. Whenever non-empty, exactly one entry carries `active: true`.

                  maxItems: 100

                  - `tab_id: string`

                    The caller-assigned identifier for this tab, unique within the inventory.

                    minLength: 1, maxLength: 4096, pattern: ^[^\x00-\x1f\x7f-\x9f\u2028\u2029]*$

                  - `title: string`

                    The title of the page the tab is showing. May be empty.

                    maxLength: 4096, pattern: ^[^\x00-\x1f\x7f-\x9f\u2028\u2029]*$

                  - `url: string`

                    The URL of the page the tab is showing. May be empty.

                    maxLength: 4096, pattern: ^[^\x00-\x1f\x7f-\x9f\u2028\u2029]*$

                  - `active: optional boolean`

                    Whether this tab is the active tab after this call. Whenever `tabs` is non-empty, exactly one entry is marked `active: true`.

                - `cache_control: optional BetaCacheControlEphemeral or null`

                  Create a cache control breakpoint at this content block.

                - `state_changes: optional array of BetaBrowserStateChange or null`

                  Tabs opened and download state changes during this call. "Nothing to report" is expressed by omitting the field, never by an empty list.

                  minItems: 1, maxItems: 200

                  - `BetaBrowserStateChangeTabOpened object`

                    A tab this call's execution opened that remains open at its end —
                    the creation delta of the `tabs` inventory, not an event log.

                    Carries only the `tab_id`; the tab's `title` and `url` live on its
                    `tabs` entry, which must include the same `tab_id`. A tab opened
                    during a failed call gets no deferred `tab_opened`; it simply appears
                    in the next result's `tabs` inventory.

                    - `type: "tab_opened"`

                    - `tab_id: string`

                      The `tab_id` of the opened tab, present in `tabs`.

                      minLength: 1, maxLength: 4096, pattern: ^[^\x00-\x1f\x7f-\x9f\u2028\u2029]*$

                  - `BetaBrowserStateChangeDownloadStarted object`

                    A file download that started during this call.

                    - `type: "download_started"`

                    - `download_id: string`

                      The caller-assigned identifier for this download, stable across the state changes reporting it.

                      minLength: 1, maxLength: 4096, pattern: ^[^\x00-\x1f\x7f-\x9f\u2028\u2029]*$

                    - `url: string`

                      The final post-redirect URL the download was served from.

                      maxLength: 4096, pattern: ^[^\x00-\x1f\x7f-\x9f\u2028\u2029]*$

                  - `BetaBrowserStateChangeDownloadCompleted object`

                    A file download that finished during this call, reported with the
                    same `download_id` as its `download_started` — or without a prior
                    `download_started`, when the download finished during the call that
                    started it (at most one state change per `download_id` per result).

                    - `type: "download_completed"`

                    - `download_id: string`

                      The caller-assigned identifier for this download, stable across the state changes reporting it.

                      minLength: 1, maxLength: 4096, pattern: ^[^\x00-\x1f\x7f-\x9f\u2028\u2029]*$

                    - `url: string`

                      The final post-redirect URL the download was served from.

                      maxLength: 4096, pattern: ^[^\x00-\x1f\x7f-\x9f\u2028\u2029]*$

                    - `path: optional string or null`

                      Where the executor saved the file, on the executor's filesystem. Only included when another tool in the same environment can read the file at that path.

                      maxLength: 4096, pattern: ^[^\x00-\x1f\x7f-\x9f\u2028\u2029]*$

                    - `size_bytes: optional number or null`

                      The completed download's size.

                      minimum: 0

                  - `BetaBrowserStateChangeDownloadFailed object`

                    A file download that failed — or was cancelled — during this call.

                    - `type: "download_failed"`

                    - `download_id: string`

                      The caller-assigned identifier for this download, stable across the state changes reporting it.

                      minLength: 1, maxLength: 4096, pattern: ^[^\x00-\x1f\x7f-\x9f\u2028\u2029]*$

                    - `url: string`

                      The final post-redirect URL the download was served from.

                      maxLength: 4096, pattern: ^[^\x00-\x1f\x7f-\x9f\u2028\u2029]*$

                    - `error: optional string or null`

                      The failure or cancellation detail, when known.

                      maxLength: 4096, pattern: ^[^\x00-\x1f\x7f-\x9f\u2028\u2029]*$

          - `is_error: optional boolean`

          - `status: optional "running" or "completed" or "failed"`

            The state of the tool call after this result. `running` keeps the call open, so that later `user` messages can send more results for it. `running` works only for a call to a custom tool that the request defines, and only when the model made that call directly, not from code execution. The request must then declare the `wait_20261101` tool. `completed` and `failed` end the call, and `failed` means the same as `is_error: true`. `status` and `is_error` cannot be sent together. Without `status`, the call ends as `failed` if `is_error` is true, and as `completed` otherwise.

            - `"running"`

            - `"completed"`

            - `"failed"`

          - `toolset_name: optional string or null`

            For a toolset member tool_result, the toolset family of the paired tool_use.

            minLength: 1, maxLength: 64, pattern: ^[a-zA-Z0-9_-]+$

        - `BetaServerToolUseBlockParam object`

          - `type: "server_tool_use"`

          - `id: string`

            pattern: ^srvtoolu_[a-zA-Z0-9_]+$

          - `input: map[unknown]`

          - `name: "advisor" or "web_search" or "web_fetch" or 5 more`

            - `"advisor"`

            - `"web_search"`

            - `"web_fetch"`

            - `"code_execution"`

            - `"bash_code_execution"`

            - `"text_editor_code_execution"`

            - `"tool_search_tool_regex"`

            - `"tool_search_tool_bm25"`

          - `cache_control: optional BetaCacheControlEphemeral or null`

            Create a cache control breakpoint at this content block.

          - `caller: optional BetaDirectCaller or BetaServerToolCaller or BetaServerToolCaller20260120`

            - `BetaDirectCaller object`

              Tool invocation directly from the model.

            - `BetaServerToolCaller object`

              Tool invocation generated by a server-side tool.

            - `BetaServerToolCaller20260120 object`

        - `BetaWebSearchToolResultBlockParam object`

          - `type: "web_search_tool_result"`

          - `content: BetaWebSearchToolResultBlockParamContent`

            - `ResultBlock = array of BetaWebSearchResultBlockParam`

              - `type: "web_search_result"`

              - `encrypted_content: string`

              - `title: string`

              - `url: string`

              - `page_age: optional string or null`

            - `BetaWebSearchToolRequestErrorObject object`

              - `type: "web_search_tool_result_error"`

              - `error_code: BetaWebSearchToolResultErrorCode`

                - `"invalid_tool_input"`

                - `"unavailable"`

                - `"max_uses_exceeded"`

                - `"too_many_requests"`

                - `"query_too_long"`

                - `"request_too_large"`

          - `tool_use_id: string`

            pattern: ^srvtoolu_[a-zA-Z0-9_]+$

          - `cache_control: optional BetaCacheControlEphemeral or null`

            Create a cache control breakpoint at this content block.

          - `caller: optional BetaDirectCaller or BetaServerToolCaller or BetaServerToolCaller20260120`

            - `BetaDirectCaller object`

              Tool invocation directly from the model.

            - `BetaServerToolCaller object`

              Tool invocation generated by a server-side tool.

            - `BetaServerToolCaller20260120 object`

        - `BetaWebFetchToolResultBlockParam object`

          - `type: "web_fetch_tool_result"`

          - `content: BetaWebFetchToolResultErrorBlockParam or BetaWebFetchBlockParam`

            - `BetaWebFetchToolResultErrorBlockParam object`

              - `type: "web_fetch_tool_result_error"`

              - `error_code: BetaWebFetchToolResultErrorCode`

                - `"invalid_tool_input"`

                - `"url_too_long"`

                - `"url_not_allowed"`

                - `"url_not_in_prior_context"`

                - `"url_not_accessible"`

                - `"unsupported_content_type"`

                - `"too_many_requests"`

                - `"max_uses_exceeded"`

                - `"unavailable"`

                - `"content_too_large"`

            - `BetaWebFetchBlockParam object`

              - `type: "web_fetch_result"`

              - `content: BetaRequestDocumentBlock`

              - `url: string`

                Fetched content URL

              - `retrieved_at: optional string or null`

                ISO 8601 timestamp when the content was retrieved

          - `tool_use_id: string`

            pattern: ^srvtoolu_[a-zA-Z0-9_]+$

          - `cache_control: optional BetaCacheControlEphemeral or null`

            Create a cache control breakpoint at this content block.

          - `caller: optional BetaDirectCaller or BetaServerToolCaller or BetaServerToolCaller20260120`

            - `BetaDirectCaller object`

              Tool invocation directly from the model.

            - `BetaServerToolCaller object`

              Tool invocation generated by a server-side tool.

            - `BetaServerToolCaller20260120 object`

        - `BetaAdvisorToolResultBlockParam object`

          - `type: "advisor_tool_result"`

          - `content: BetaAdvisorToolResultErrorParam or BetaAdvisorResultBlockParam or BetaAdvisorRedactedResultBlockParam`

            - `BetaAdvisorToolResultErrorParam object`

              - `type: "advisor_tool_result_error"`

              - `error_code: "max_uses_exceeded" or "prompt_too_long" or "too_many_requests" or 4 more`

                - `"max_uses_exceeded"`

                - `"prompt_too_long"`

                - `"too_many_requests"`

                - `"overloaded"`

                - `"unavailable"`

                - `"execution_time_exceeded"`

                - `"model_not_found"`

            - `BetaAdvisorResultBlockParam object`

              - `type: "advisor_result"`

              - `text: string`

              - `stop_reason: optional string or null`

            - `BetaAdvisorRedactedResultBlockParam object`

              - `type: "advisor_redacted_result"`

              - `encrypted_content: string`

                Opaque blob produced by a prior response; must be round-tripped verbatim.

              - `stop_reason: optional string or null`

          - `tool_use_id: string`

            pattern: ^srvtoolu_[a-zA-Z0-9_]+$

          - `cache_control: optional BetaCacheControlEphemeral or null`

            Create a cache control breakpoint at this content block.

        - `BetaCodeExecutionToolResultBlockParam object`

          - `type: "code_execution_tool_result"`

          - `content: BetaCodeExecutionToolResultBlockParamContent`

            - `BetaCodeExecutionToolResultErrorParam object`

              - `type: "code_execution_tool_result_error"`

              - `error_code: BetaCodeExecutionToolResultErrorCode`

                - `"invalid_tool_input"`

                - `"unavailable"`

                - `"too_many_requests"`

                - `"execution_time_exceeded"`

            - `BetaCodeExecutionResultBlockParam object`

              - `type: "code_execution_result"`

              - `content: array of BetaCodeExecutionOutputBlockParam`

                - `type: "code_execution_output"`

                - `file_id: string`

              - `return_code: number`

              - `stderr: string`

              - `stdout: string`

            - `BetaEncryptedCodeExecutionResultBlockParam object`

              The output and exit code of Python code that Claude ran with the code execution tool, with standard output in encrypted form, sent back in a later request.

              - `type: "encrypted_code_execution_result"`

              - `content: array of BetaCodeExecutionOutputBlockParam`

                - `type: "code_execution_output"`

                - `file_id: string`

              - `encrypted_stdout: string`

              - `return_code: number`

              - `stderr: string`

          - `tool_use_id: string`

            pattern: ^srvtoolu_[a-zA-Z0-9_]+$

          - `cache_control: optional BetaCacheControlEphemeral or null`

            Create a cache control breakpoint at this content block.

        - `BetaBashCodeExecutionToolResultBlockParam object`

          - `type: "bash_code_execution_tool_result"`

          - `content: BetaBashCodeExecutionToolResultErrorParam or BetaBashCodeExecutionResultBlockParam`

            - `BetaBashCodeExecutionToolResultErrorParam object`

              - `type: "bash_code_execution_tool_result_error"`

              - `error_code: "invalid_tool_input" or "unavailable" or "too_many_requests" or 2 more`

                - `"invalid_tool_input"`

                - `"unavailable"`

                - `"too_many_requests"`

                - `"execution_time_exceeded"`

                - `"output_file_too_large"`

            - `BetaBashCodeExecutionResultBlockParam object`

              - `type: "bash_code_execution_result"`

              - `content: array of BetaBashCodeExecutionOutputBlockParam`

                - `type: "bash_code_execution_output"`

                - `file_id: string`

              - `return_code: number`

              - `stderr: string`

              - `stdout: string`

          - `tool_use_id: string`

            pattern: ^srvtoolu_[a-zA-Z0-9_]+$

          - `cache_control: optional BetaCacheControlEphemeral or null`

            Create a cache control breakpoint at this content block.

        - `BetaTextEditorCodeExecutionToolResultBlockParam object`

          - `type: "text_editor_code_execution_tool_result"`

          - `content: BetaTextEditorCodeExecutionToolResultErrorParam or BetaTextEditorCodeExecutionViewResultBlockParam or BetaTextEditorCodeExecutionCreateResultBlockParam or BetaTextEditorCodeExecutionStrReplaceResultBlockParam`

            - `BetaTextEditorCodeExecutionToolResultErrorParam object`

              - `type: "text_editor_code_execution_tool_result_error"`

              - `error_code: "invalid_tool_input" or "unavailable" or "too_many_requests" or 2 more`

                - `"invalid_tool_input"`

                - `"unavailable"`

                - `"too_many_requests"`

                - `"execution_time_exceeded"`

                - `"file_not_found"`

              - `error_message: optional string or null`

            - `BetaTextEditorCodeExecutionViewResultBlockParam object`

              - `type: "text_editor_code_execution_view_result"`

              - `content: string`

              - `file_type: "text" or "image" or "pdf"`

                - `"text"`

                - `"image"`

                - `"pdf"`

              - `num_lines: optional number or null`

              - `start_line: optional number or null`

              - `total_lines: optional number or null`

            - `BetaTextEditorCodeExecutionCreateResultBlockParam object`

              - `type: "text_editor_code_execution_create_result"`

              - `is_file_update: boolean`

            - `BetaTextEditorCodeExecutionStrReplaceResultBlockParam object`

              - `type: "text_editor_code_execution_str_replace_result"`

              - `lines: optional array of string or null`

              - `new_lines: optional number or null`

              - `new_start: optional number or null`

              - `old_lines: optional number or null`

              - `old_start: optional number or null`

          - `tool_use_id: string`

            pattern: ^srvtoolu_[a-zA-Z0-9_]+$

          - `cache_control: optional BetaCacheControlEphemeral or null`

            Create a cache control breakpoint at this content block.

        - `BetaToolSearchToolResultBlockParam object`

          - `type: "tool_search_tool_result"`

          - `content: BetaToolSearchToolResultErrorParam or BetaToolSearchToolSearchResultBlockParam`

            - `BetaToolSearchToolResultErrorParam object`

              - `type: "tool_search_tool_result_error"`

              - `error_code: "invalid_tool_input" or "unavailable" or "too_many_requests" or "execution_time_exceeded"`

                - `"invalid_tool_input"`

                - `"unavailable"`

                - `"too_many_requests"`

                - `"execution_time_exceeded"`

              - `error_message: optional string or null`

            - `BetaToolSearchToolSearchResultBlockParam object`

              - `type: "tool_search_tool_search_result"`

              - `tool_references: array of BetaToolReferenceBlockParam`

                - `type: "tool_reference"`

                - `tool_name: string`

                  minLength: 1, maxLength: 256, pattern: ^[a-zA-Z0-9_-]{1,256}$

                - `cache_control: optional BetaCacheControlEphemeral or null`

                  Create a cache control breakpoint at this content block.

          - `tool_use_id: string`

            pattern: ^srvtoolu_[a-zA-Z0-9_]+$

          - `cache_control: optional BetaCacheControlEphemeral or null`

            Create a cache control breakpoint at this content block.

        - `BetaMCPToolUseBlockParam object`

          - `type: "mcp_tool_use"`

          - `id: string`

            pattern: ^[a-zA-Z0-9_-]+$

          - `input: map[unknown]`

          - `name: string`

          - `server_name: string`

            The name of the MCP server

          - `cache_control: optional BetaCacheControlEphemeral or null`

            Create a cache control breakpoint at this content block.

        - `BetaRequestMCPToolResultBlockParam object`

          - `type: "mcp_tool_result"`

          - `tool_use_id: string`

            pattern: ^[a-zA-Z0-9_-]+$

          - `cache_control: optional BetaCacheControlEphemeral or null`

            Create a cache control breakpoint at this content block.

          - `content: optional string or array of BetaMCPToolResultContentParam`

            - `string`

            - `BetaMCPToolResultBlockParamContent = array of BetaMCPToolResultContentParam`

              - `BetaTextBlockParam object`

              - `BetaMCPToolResultImageBlockParam object`

                An image from an MCP tool's result, sent back from an earlier response.

                - `type: "image"`

                - `source: BetaBase64ImageSource`

                  The image's media type and base64 data.

                  - `BetaBase64ImageSource object`

                - `transformations: optional BetaImageTransformationsParam or null`

                  Configures the transformations the server applies to this image before the model observes it.

          - `is_error: optional boolean`

        - `BetaContainerUploadBlockParam object`

          A content block that represents a file to be uploaded to the container
          Files uploaded via this block will be available in the container's input directory.

          - `type: "container_upload"`

          - `file_id: string`

          - `cache_control: optional BetaCacheControlEphemeral or null`

            Create a cache control breakpoint at this content block.

        - `BetaCompactionBlockParam object`

          A compaction block containing summary of previous context.

          Users should round-trip these blocks from responses to subsequent requests
          to maintain context across compaction boundaries.

          When content is None, the block represents a failed compaction. The server
          treats these as no-ops. Empty string content is not allowed.

          - `type: "compaction"`

          - `cache_control: optional BetaCacheControlEphemeral or null`

            Create a cache control breakpoint at this content block.

          - `content: optional string or null`

            Summary of previously compacted content, or null if compaction failed

          - `encrypted_content: optional string or null`

            Opaque metadata from prior compaction, to be round-tripped verbatim

          - `signature: optional string or null`

            The block's signature as returned, to be sent back verbatim

          - `tool_changes: optional array of BetaRequestToolAdditionBlock or BetaRequestToolRemovalBlock or null`

            The tool changes of the compacted range, as the server returned them on this block: the `tool_addition` and `tool_removal` entries that take the request's `tools` to the tool set in effect at the end of the range. Send them back unchanged with the block.

            - `BetaRequestToolAdditionBlock object`

              Mid-conversation directive to make a tool available.

              `tool` is a reference to a tool (or MCP toolset) declared in the
              request's `tools`. Under the `inline-tools-2026-09-15` beta it may
              instead be a reference to a tool defined earlier in `messages`, or a
              `tool_definition` object that carries an inline tool definition in
              `definition` (the same object a `tools` entry holds). An `mcp_toolset`
              definition also requires `mcp-client-2026-09-15` or a later MCP beta. The tool is
              offered to the model from this point in the conversation onward.

              - `type: "tool_addition"`

              - `tool: BetaToolChangeToolReference or BetaToolChangeMCPToolReference or BetaToolChangeMCPToolsetReference or BetaToolChangeToolDefinitionParam`

                - `BetaToolChangeToolReference object`

                  Reference to a single tool, by the name the model uses to call it: a
                  tool declared in `tools` or defined by an earlier `tool_addition`
                  block. Does not accept the composed `{server}_{name}` form the server
                  assigns to MCP-resolved tools; use `mcp_tool_reference` or
                  `mcp_toolset_reference` for those.

                  - `type: "tool_reference"`

                  - `name: string`

                    pattern: ^[a-zA-Z0-9_-]{1,128}$

                - `BetaToolChangeMCPToolReference object`

                  Reference to a single MCP tool by its server and remote name; the
                  same `server_name`/`name` pair `mcp_tool_use` carries.

                  - `type: "mcp_tool_reference"`

                  - `name: string`

                  - `server_name: string`

                - `BetaToolChangeMCPToolsetReference object`

                  Reference to every tool in the named MCP server's toolset.

                  - `type: "mcp_toolset_reference"`

                  - `server_name: string`

                - `BetaToolChangeToolDefinitionParam object`

                  A tool defined by value: `definition` is a `tools` entry (any kind
                  `tools` accepts, an MCP toolset included). An `mcp_toolset` given here
                  also requires `mcp-client-2026-09-15` or a later MCP beta.

                  - `type: "tool_definition"`

                  - `definition: BetaToolUnion`

                    - `BetaTool object`

                      - `type: optional "custom" or null`

                      - `input_schema: object`

                        [JSON schema](https://json-schema.org/draft/2020-12) for this tool's input.

                        This defines the shape of the `input` that your tool accepts and that the model will produce.

                        - `type: "object"`

                        - `properties: optional map[unknown] or null`

                        - `required: optional array of string or null`

                      - `name: string`

                        Name of the tool.

                        This is how the tool will be called by the model and in `tool_use` blocks.

                        minLength: 1, maxLength: 128, pattern: ^[a-zA-Z0-9_-]{1,128}$

                      - `allowed_callers: optional array of "direct" or "code_execution_20250825" or "code_execution_20260120" or "code_execution_20260521"`

                        - `"direct"`

                        - `"code_execution_20250825"`

                        - `"code_execution_20260120"`

                        - `"code_execution_20260521"`

                      - `cache_control: optional BetaCacheControlEphemeral or null`

                        Create a cache control breakpoint at this content block.

                      - `defer_loading: optional boolean`

                        If true, tool will not be included in initial system prompt. Only loaded when returned via tool_reference from tool search.

                      - `description: optional string`

                        Description of what this tool does.

                        Tool descriptions should be as detailed as possible. The more information that the model has about what the tool is and how to use it, the better it will perform. You can use natural language descriptions to reinforce important aspects of the tool input JSON schema.

                      - `eager_input_streaming: optional boolean or null`

                        Enable eager input streaming for this tool. When true, tool input parameters will be streamed incrementally as they are generated, and types will be inferred on-the-fly rather than buffering the full JSON output. When false, streaming is disabled for this tool even if the fine-grained-tool-streaming beta is active. When null (default), uses the default behavior based on beta headers.

                      - `input_examples: optional array of map[unknown]`

                      - `strict: optional boolean`

                        When true, guarantees schema validation on tool names and inputs

                    - `BetaToolBash20241022 object`

                      - `type: "bash_20241022"`

                      - `name: "bash"`

                        Name of the tool.

                        This is how the tool will be called by the model and in `tool_use` blocks.

                      - `allowed_callers: optional array of "direct" or "code_execution_20250825" or "code_execution_20260120" or "code_execution_20260521"`

                        - `"direct"`

                        - `"code_execution_20250825"`

                        - `"code_execution_20260120"`

                        - `"code_execution_20260521"`

                      - `cache_control: optional BetaCacheControlEphemeral or null`

                        Create a cache control breakpoint at this content block.

                      - `defer_loading: optional boolean`

                        If true, tool will not be included in initial system prompt. Only loaded when returned via tool_reference from tool search.

                      - `input_examples: optional array of map[unknown]`

                      - `strict: optional boolean`

                        When true, guarantees schema validation on tool names and inputs

                    - `BetaToolBash20250124 object`

                      - `type: "bash_20250124"`

                      - `name: "bash"`

                        Name of the tool.

                        This is how the tool will be called by the model and in `tool_use` blocks.

                      - `allowed_callers: optional array of "direct" or "code_execution_20250825" or "code_execution_20260120" or "code_execution_20260521"`

                        - `"direct"`

                        - `"code_execution_20250825"`

                        - `"code_execution_20260120"`

                        - `"code_execution_20260521"`

                      - `cache_control: optional BetaCacheControlEphemeral or null`

                        Create a cache control breakpoint at this content block.

                      - `defer_loading: optional boolean`

                        If true, tool will not be included in initial system prompt. Only loaded when returned via tool_reference from tool search.

                      - `input_examples: optional array of map[unknown]`

                      - `strict: optional boolean`

                        When true, guarantees schema validation on tool names and inputs

                    - `BetaCodeExecutionTool20250522 object`

                      - `type: "code_execution_20250522"`

                      - `name: "code_execution"`

                        Name of the tool.

                        This is how the tool will be called by the model and in `tool_use` blocks.

                      - `allowed_callers: optional array of "direct" or "code_execution_20250825" or "code_execution_20260120" or "code_execution_20260521"`

                        - `"direct"`

                        - `"code_execution_20250825"`

                        - `"code_execution_20260120"`

                        - `"code_execution_20260521"`

                      - `cache_control: optional BetaCacheControlEphemeral or null`

                        Create a cache control breakpoint at this content block.

                      - `defer_loading: optional boolean`

                        If true, tool will not be included in initial system prompt. Only loaded when returned via tool_reference from tool search.

                      - `strict: optional boolean`

                        When true, guarantees schema validation on tool names and inputs

                    - `BetaCodeExecutionTool20250825 object`

                      - `type: "code_execution_20250825"`

                      - `name: "code_execution"`

                        Name of the tool.

                        This is how the tool will be called by the model and in `tool_use` blocks.

                      - `allowed_callers: optional array of "direct" or "code_execution_20250825" or "code_execution_20260120" or "code_execution_20260521"`

                        - `"direct"`

                        - `"code_execution_20250825"`

                        - `"code_execution_20260120"`

                        - `"code_execution_20260521"`

                      - `cache_control: optional BetaCacheControlEphemeral or null`

                        Create a cache control breakpoint at this content block.

                      - `defer_loading: optional boolean`

                        If true, tool will not be included in initial system prompt. Only loaded when returned via tool_reference from tool search.

                      - `strict: optional boolean`

                        When true, guarantees schema validation on tool names and inputs

                    - `BetaCodeExecutionTool20260120 object`

                      A `tools` entry for the code execution tool, version `code_execution_20260120`. It adds REPL state persistence to version `code_execution_20250825`.

                      REPL state persistence applies with programmatic tool calling. With it, the Python interpreter state, such as variable bindings, persists across requests that reuse the container.

                      See the [code execution tool guide](https://platform.claude.com/docs/en/agents-and-tools/tool-use/code-execution-tool?sdk=http#tool-versions) to learn what each tool version adds.

                      - `type: "code_execution_20260120"`

                      - `name: "code_execution"`

                        Name of the tool.

                        This is how the tool will be called by the model and in `tool_use` blocks.

                      - `allowed_callers: optional array of "direct" or "code_execution_20250825" or "code_execution_20260120" or "code_execution_20260521"`

                        - `"direct"`

                        - `"code_execution_20250825"`

                        - `"code_execution_20260120"`

                        - `"code_execution_20260521"`

                      - `cache_control: optional BetaCacheControlEphemeral or null`

                        Create a cache control breakpoint at this content block.

                      - `defer_loading: optional boolean`

                        If true, tool will not be included in initial system prompt. Only loaded when returned via tool_reference from tool search.

                      - `strict: optional boolean`

                        When true, guarantees schema validation on tool names and inputs

                    - `BetaCodeExecutionTool20260521 object`

                      Code execution tool with REPL state persistence.

                      - `type: "code_execution_20260521"`

                      - `name: "code_execution"`

                        Name of the tool.

                        This is how the tool will be called by the model and in `tool_use` blocks.

                      - `allowed_callers: optional array of "direct" or "code_execution_20250825" or "code_execution_20260120" or "code_execution_20260521"`

                        - `"direct"`

                        - `"code_execution_20250825"`

                        - `"code_execution_20260120"`

                        - `"code_execution_20260521"`

                      - `cache_control: optional BetaCacheControlEphemeral or null`

                        Create a cache control breakpoint at this content block.

                      - `defer_loading: optional boolean`

                        If true, tool will not be included in initial system prompt. Only loaded when returned via tool_reference from tool search.

                      - `strict: optional boolean`

                        When true, guarantees schema validation on tool names and inputs

                    - `BetaBrowserToolset20260801 object`

                      The browser toolset: a single `tools[]` entry (carrying no
                      `name`) that declares the browser tool family. The model is served
                      the family's tool with any members disabled via `configs` removed
                      from its schema.

                      - `type: "browser_toolset_20260801"`

                      - `cache_control: optional BetaCacheControlEphemeral or null`

                        Create a cache control breakpoint at this content block.

                      - `configs: optional BetaBrowserToolsetConfigs or null`

                        Sparse per-member overrides, keyed by member name. Absent, null, and {} are equivalent; a member's defaults apply wherever its key is absent.

                        - `type: optional BetaBrowserTypeConfig or null`

                          `type`'s config overrides.

                          - `defer_loading: optional boolean or null`

                            Defer loading for this member. Must resolve to the same value on every enabled member of the toolset.

                          - `enabled: optional boolean or null`

                            Whether this member is offered to the model. Default is per member, per the toolset's documentation. A member whose enabled resolves false is withheld from the served schema.

                        - `close_tab: optional BetaBrowserCloseTabConfig or null`

                          `close_tab`'s config overrides.

                          - `defer_loading: optional boolean or null`

                            Defer loading for this member. Must resolve to the same value on every enabled member of the toolset.

                          - `enabled: optional boolean or null`

                            Whether this member is offered to the model. Default is per member, per the toolset's documentation. A member whose enabled resolves false is withheld from the served schema.

                        - `double_click: optional BetaBrowserDoubleClickConfig or null`

                          `double_click`'s config overrides.

                          - `defer_loading: optional boolean or null`

                            Defer loading for this member. Must resolve to the same value on every enabled member of the toolset.

                          - `enabled: optional boolean or null`

                            Whether this member is offered to the model. Default is per member, per the toolset's documentation. A member whose enabled resolves false is withheld from the served schema.

                        - `file_upload: optional BetaBrowserFileUploadConfig or null`

                          `file_upload`'s config overrides.

                          - `defer_loading: optional boolean or null`

                            Defer loading for this member. Must resolve to the same value on every enabled member of the toolset.

                          - `enabled: optional boolean or null`

                            Whether this member is offered to the model. Default is per member, per the toolset's documentation. A member whose enabled resolves false is withheld from the served schema.

                        - `find: optional BetaBrowserFindConfig or null`

                          `find`'s config overrides.

                          - `defer_loading: optional boolean or null`

                            Defer loading for this member. Must resolve to the same value on every enabled member of the toolset.

                          - `enabled: optional boolean or null`

                            Whether this member is offered to the model. Default is per member, per the toolset's documentation. A member whose enabled resolves false is withheld from the served schema.

                        - `form_input: optional BetaBrowserFormInputConfig or null`

                          `form_input`'s config overrides.

                          - `defer_loading: optional boolean or null`

                            Defer loading for this member. Must resolve to the same value on every enabled member of the toolset.

                          - `enabled: optional boolean or null`

                            Whether this member is offered to the model. Default is per member, per the toolset's documentation. A member whose enabled resolves false is withheld from the served schema.

                        - `get_page_text: optional BetaBrowserGetPageTextConfig or null`

                          `get_page_text`'s config overrides.

                          - `defer_loading: optional boolean or null`

                            Defer loading for this member. Must resolve to the same value on every enabled member of the toolset.

                          - `enabled: optional boolean or null`

                            Whether this member is offered to the model. Default is per member, per the toolset's documentation. A member whose enabled resolves false is withheld from the served schema.

                        - `hold_key: optional BetaBrowserHoldKeyConfig or null`

                          `hold_key`'s config overrides.

                          - `defer_loading: optional boolean or null`

                            Defer loading for this member. Must resolve to the same value on every enabled member of the toolset.

                          - `enabled: optional boolean or null`

                            Whether this member is offered to the model. Default is per member, per the toolset's documentation. A member whose enabled resolves false is withheld from the served schema.

                        - `hover: optional BetaBrowserHoverConfig or null`

                          `hover`'s config overrides.

                          - `defer_loading: optional boolean or null`

                            Defer loading for this member. Must resolve to the same value on every enabled member of the toolset.

                          - `enabled: optional boolean or null`

                            Whether this member is offered to the model. Default is per member, per the toolset's documentation. A member whose enabled resolves false is withheld from the served schema.

                        - `javascript_exec: optional BetaBrowserJavaScriptExecConfig or null`

                          `javascript_exec`'s config overrides.

                          - `defer_loading: optional boolean or null`

                            Defer loading for this member. Must resolve to the same value on every enabled member of the toolset.

                          - `enabled: optional boolean or null`

                            Whether this member is offered to the model. Default is per member, per the toolset's documentation. A member whose enabled resolves false is withheld from the served schema.

                        - `key: optional BetaBrowserKeyConfig or null`

                          `key`'s config overrides.

                          - `defer_loading: optional boolean or null`

                            Defer loading for this member. Must resolve to the same value on every enabled member of the toolset.

                          - `enabled: optional boolean or null`

                            Whether this member is offered to the model. Default is per member, per the toolset's documentation. A member whose enabled resolves false is withheld from the served schema.

                        - `left_click: optional BetaBrowserLeftClickConfig or null`

                          `left_click`'s config overrides.

                          - `defer_loading: optional boolean or null`

                            Defer loading for this member. Must resolve to the same value on every enabled member of the toolset.

                          - `enabled: optional boolean or null`

                            Whether this member is offered to the model. Default is per member, per the toolset's documentation. A member whose enabled resolves false is withheld from the served schema.

                        - `left_click_drag: optional BetaBrowserLeftClickDragConfig or null`

                          `left_click_drag`'s config overrides.

                          - `defer_loading: optional boolean or null`

                            Defer loading for this member. Must resolve to the same value on every enabled member of the toolset.

                          - `enabled: optional boolean or null`

                            Whether this member is offered to the model. Default is per member, per the toolset's documentation. A member whose enabled resolves false is withheld from the served schema.

                        - `left_mouse_down: optional BetaBrowserLeftMouseDownConfig or null`

                          `left_mouse_down`'s config overrides.

                          - `defer_loading: optional boolean or null`

                            Defer loading for this member. Must resolve to the same value on every enabled member of the toolset.

                          - `enabled: optional boolean or null`

                            Whether this member is offered to the model. Default is per member, per the toolset's documentation. A member whose enabled resolves false is withheld from the served schema.

                        - `left_mouse_up: optional BetaBrowserLeftMouseUpConfig or null`

                          `left_mouse_up`'s config overrides.

                          - `defer_loading: optional boolean or null`

                            Defer loading for this member. Must resolve to the same value on every enabled member of the toolset.

                          - `enabled: optional boolean or null`

                            Whether this member is offered to the model. Default is per member, per the toolset's documentation. A member whose enabled resolves false is withheld from the served schema.

                        - `list_tabs: optional BetaBrowserListTabsConfig or null`

                          `list_tabs`'s config overrides.

                          - `defer_loading: optional boolean or null`

                            Defer loading for this member. Must resolve to the same value on every enabled member of the toolset.

                          - `enabled: optional boolean or null`

                            Whether this member is offered to the model. Default is per member, per the toolset's documentation. A member whose enabled resolves false is withheld from the served schema.

                        - `middle_click: optional BetaBrowserMiddleClickConfig or null`

                          `middle_click`'s config overrides.

                          - `defer_loading: optional boolean or null`

                            Defer loading for this member. Must resolve to the same value on every enabled member of the toolset.

                          - `enabled: optional boolean or null`

                            Whether this member is offered to the model. Default is per member, per the toolset's documentation. A member whose enabled resolves false is withheld from the served schema.

                        - `mouse_move: optional BetaBrowserMouseMoveConfig or null`

                          `mouse_move`'s config overrides.

                          - `defer_loading: optional boolean or null`

                            Defer loading for this member. Must resolve to the same value on every enabled member of the toolset.

                          - `enabled: optional boolean or null`

                            Whether this member is offered to the model. Default is per member, per the toolset's documentation. A member whose enabled resolves false is withheld from the served schema.

                        - `navigate: optional BetaBrowserNavigateConfig or null`

                          `navigate`'s config overrides.

                          - `defer_loading: optional boolean or null`

                            Defer loading for this member. Must resolve to the same value on every enabled member of the toolset.

                          - `enabled: optional boolean or null`

                            Whether this member is offered to the model. Default is per member, per the toolset's documentation. A member whose enabled resolves false is withheld from the served schema.

                        - `new_tab: optional BetaBrowserNewTabConfig or null`

                          `new_tab`'s config overrides.

                          - `defer_loading: optional boolean or null`

                            Defer loading for this member. Must resolve to the same value on every enabled member of the toolset.

                          - `enabled: optional boolean or null`

                            Whether this member is offered to the model. Default is per member, per the toolset's documentation. A member whose enabled resolves false is withheld from the served schema.

                        - `read_console: optional BetaBrowserReadConsoleConfig or null`

                          `read_console`'s config overrides.

                          - `defer_loading: optional boolean or null`

                            Defer loading for this member. Must resolve to the same value on every enabled member of the toolset.

                          - `enabled: optional boolean or null`

                            Whether this member is offered to the model. Default is per member, per the toolset's documentation. A member whose enabled resolves false is withheld from the served schema.

                        - `read_network: optional BetaBrowserReadNetworkConfig or null`

                          `read_network`'s config overrides.

                          - `defer_loading: optional boolean or null`

                            Defer loading for this member. Must resolve to the same value on every enabled member of the toolset.

                          - `enabled: optional boolean or null`

                            Whether this member is offered to the model. Default is per member, per the toolset's documentation. A member whose enabled resolves false is withheld from the served schema.

                        - `read_page: optional BetaBrowserReadPageConfig or null`

                          `read_page`'s config overrides.

                          - `defer_loading: optional boolean or null`

                            Defer loading for this member. Must resolve to the same value on every enabled member of the toolset.

                          - `enabled: optional boolean or null`

                            Whether this member is offered to the model. Default is per member, per the toolset's documentation. A member whose enabled resolves false is withheld from the served schema.

                        - `right_click: optional BetaBrowserRightClickConfig or null`

                          `right_click`'s config overrides.

                          - `defer_loading: optional boolean or null`

                            Defer loading for this member. Must resolve to the same value on every enabled member of the toolset.

                          - `enabled: optional boolean or null`

                            Whether this member is offered to the model. Default is per member, per the toolset's documentation. A member whose enabled resolves false is withheld from the served schema.

                        - `screenshot: optional BetaBrowserScreenshotConfig or null`

                          `screenshot`'s config overrides.

                          - `defer_loading: optional boolean or null`

                            Defer loading for this member. Must resolve to the same value on every enabled member of the toolset.

                          - `enabled: optional boolean or null`

                            Whether this member is offered to the model. Default is per member, per the toolset's documentation. A member whose enabled resolves false is withheld from the served schema.

                        - `scroll: optional BetaBrowserScrollConfig or null`

                          `scroll`'s config overrides.

                          - `defer_loading: optional boolean or null`

                            Defer loading for this member. Must resolve to the same value on every enabled member of the toolset.

                          - `enabled: optional boolean or null`

                            Whether this member is offered to the model. Default is per member, per the toolset's documentation. A member whose enabled resolves false is withheld from the served schema.

                        - `scroll_to: optional BetaBrowserScrollToConfig or null`

                          `scroll_to`'s config overrides.

                          - `defer_loading: optional boolean or null`

                            Defer loading for this member. Must resolve to the same value on every enabled member of the toolset.

                          - `enabled: optional boolean or null`

                            Whether this member is offered to the model. Default is per member, per the toolset's documentation. A member whose enabled resolves false is withheld from the served schema.

                        - `switch_tab: optional BetaBrowserSwitchTabConfig or null`

                          `switch_tab`'s config overrides.

                          - `defer_loading: optional boolean or null`

                            Defer loading for this member. Must resolve to the same value on every enabled member of the toolset.

                          - `enabled: optional boolean or null`

                            Whether this member is offered to the model. Default is per member, per the toolset's documentation. A member whose enabled resolves false is withheld from the served schema.

                        - `triple_click: optional BetaBrowserTripleClickConfig or null`

                          `triple_click`'s config overrides.

                          - `defer_loading: optional boolean or null`

                            Defer loading for this member. Must resolve to the same value on every enabled member of the toolset.

                          - `enabled: optional boolean or null`

                            Whether this member is offered to the model. Default is per member, per the toolset's documentation. A member whose enabled resolves false is withheld from the served schema.

                        - `wait: optional BetaBrowserWaitConfig or null`

                          `wait`'s config overrides.

                          - `defer_loading: optional boolean or null`

                            Defer loading for this member. Must resolve to the same value on every enabled member of the toolset.

                          - `enabled: optional boolean or null`

                            Whether this member is offered to the model. Default is per member, per the toolset's documentation. A member whose enabled resolves false is withheld from the served schema.

                        - `zoom: optional BetaBrowserZoomConfig or null`

                          `zoom`'s config overrides.

                          - `defer_loading: optional boolean or null`

                            Defer loading for this member. Must resolve to the same value on every enabled member of the toolset.

                          - `enabled: optional boolean or null`

                            Whether this member is offered to the model. Default is per member, per the toolset's documentation. A member whose enabled resolves false is withheld from the served schema.

                    - `BetaToolComputerUse20241022 object`

                      - `type: "computer_20241022"`

                      - `display_height_px: number`

                        The height of the display in pixels.

                        minimum: 1

                      - `display_width_px: number`

                        The width of the display in pixels.

                        minimum: 1

                      - `name: "computer"`

                        Name of the tool.

                        This is how the tool will be called by the model and in `tool_use` blocks.

                      - `allowed_callers: optional array of "direct" or "code_execution_20250825" or "code_execution_20260120" or "code_execution_20260521"`

                        - `"direct"`

                        - `"code_execution_20250825"`

                        - `"code_execution_20260120"`

                        - `"code_execution_20260521"`

                      - `cache_control: optional BetaCacheControlEphemeral or null`

                        Create a cache control breakpoint at this content block.

                      - `defer_loading: optional boolean`

                        If true, tool will not be included in initial system prompt. Only loaded when returned via tool_reference from tool search.

                      - `display_number: optional number or null`

                        The X11 display number (e.g. 0, 1) for the display.

                        minimum: 0

                      - `input_examples: optional array of map[unknown]`

                      - `strict: optional boolean`

                        When true, guarantees schema validation on tool names and inputs

                    - `BetaMemoryTool20250818 object`

                      - `type: "memory_20250818"`

                      - `name: "memory"`

                        Name of the tool.

                        This is how the tool will be called by the model and in `tool_use` blocks.

                      - `allowed_callers: optional array of "direct" or "code_execution_20250825" or "code_execution_20260120" or "code_execution_20260521"`

                        - `"direct"`

                        - `"code_execution_20250825"`

                        - `"code_execution_20260120"`

                        - `"code_execution_20260521"`

                      - `cache_control: optional BetaCacheControlEphemeral or null`

                        Create a cache control breakpoint at this content block.

                      - `defer_loading: optional boolean`

                        If true, tool will not be included in initial system prompt. Only loaded when returned via tool_reference from tool search.

                      - `input_examples: optional array of map[unknown]`

                      - `strict: optional boolean`

                        When true, guarantees schema validation on tool names and inputs

                    - `BetaToolComputerUse20250124 object`

                      - `type: "computer_20250124"`

                      - `display_height_px: number`

                        The height of the display in pixels.

                        minimum: 1

                      - `display_width_px: number`

                        The width of the display in pixels.

                        minimum: 1

                      - `name: "computer"`

                        Name of the tool.

                        This is how the tool will be called by the model and in `tool_use` blocks.

                      - `allowed_callers: optional array of "direct" or "code_execution_20250825" or "code_execution_20260120" or "code_execution_20260521"`

                        - `"direct"`

                        - `"code_execution_20250825"`

                        - `"code_execution_20260120"`

                        - `"code_execution_20260521"`

                      - `cache_control: optional BetaCacheControlEphemeral or null`

                        Create a cache control breakpoint at this content block.

                      - `defer_loading: optional boolean`

                        If true, tool will not be included in initial system prompt. Only loaded when returned via tool_reference from tool search.

                      - `display_number: optional number or null`

                        The X11 display number (e.g. 0, 1) for the display.

                        minimum: 0

                      - `input_examples: optional array of map[unknown]`

                      - `strict: optional boolean`

                        When true, guarantees schema validation on tool names and inputs

                    - `BetaToolTextEditor20241022 object`

                      - `type: "text_editor_20241022"`

                      - `name: "str_replace_editor"`

                        Name of the tool.

                        This is how the tool will be called by the model and in `tool_use` blocks.

                      - `allowed_callers: optional array of "direct" or "code_execution_20250825" or "code_execution_20260120" or "code_execution_20260521"`

                        - `"direct"`

                        - `"code_execution_20250825"`

                        - `"code_execution_20260120"`

                        - `"code_execution_20260521"`

                      - `cache_control: optional BetaCacheControlEphemeral or null`

                        Create a cache control breakpoint at this content block.

                      - `defer_loading: optional boolean`

                        If true, tool will not be included in initial system prompt. Only loaded when returned via tool_reference from tool search.

                      - `input_examples: optional array of map[unknown]`

                      - `strict: optional boolean`

                        When true, guarantees schema validation on tool names and inputs

                    - `BetaToolComputerUse20251124 object`

                      - `type: "computer_20251124"`

                      - `display_height_px: number`

                        The height of the display in pixels.

                        minimum: 1

                      - `display_width_px: number`

                        The width of the display in pixels.

                        minimum: 1

                      - `name: "computer"`

                        Name of the tool.

                        This is how the tool will be called by the model and in `tool_use` blocks.

                      - `allowed_callers: optional array of "direct" or "code_execution_20250825" or "code_execution_20260120" or "code_execution_20260521"`

                        - `"direct"`

                        - `"code_execution_20250825"`

                        - `"code_execution_20260120"`

                        - `"code_execution_20260521"`

                      - `cache_control: optional BetaCacheControlEphemeral or null`

                        Create a cache control breakpoint at this content block.

                      - `defer_loading: optional boolean`

                        If true, tool will not be included in initial system prompt. Only loaded when returned via tool_reference from tool search.

                      - `display_number: optional number or null`

                        The X11 display number (e.g. 0, 1) for the display.

                        minimum: 0

                      - `enable_zoom: optional boolean`

                        Whether to enable an action to take a zoomed-in screenshot of the screen.

                      - `input_examples: optional array of map[unknown]`

                      - `strict: optional boolean`

                        When true, guarantees schema validation on tool names and inputs

                    - `BetaComputerToolset20260801 object`

                      The computer toolset: a single `tools[]` entry (carrying no
                      `name`) that declares the computer tool family. The model is
                      served the family's tool with any members disabled via `configs`
                      removed from its schema. Every member is enabled by default, zoom
                      included. The single-tool options `display_number` and
                      `enable_zoom` are not fields of a toolset entry — it carries only
                      `type`, `configs`, and `cache_control`; zoom is controlled
                      via `configs.zoom.enabled`.

                      - `type: "computer_toolset_20260801"`

                      - `cache_control: optional BetaCacheControlEphemeral or null`

                        Create a cache control breakpoint at this content block.

                      - `configs: optional BetaComputerToolsetConfigs or null`

                        Sparse per-member overrides, keyed by member name. Absent, null, and {} are equivalent; a member's defaults apply wherever its key is absent.

                        - `type: optional BetaComputerTypeConfig or null`

                          `type`'s config overrides.

                          - `defer_loading: optional boolean or null`

                            Defer loading for this member. Must resolve to the same value on every enabled member of the toolset.

                          - `enabled: optional boolean or null`

                            Whether this member is offered to the model. Default is per member, per the toolset's documentation. A member whose enabled resolves false is withheld from the served schema.

                        - `cursor_position: optional BetaComputerCursorPositionConfig or null`

                          `cursor_position`'s config overrides.

                          - `defer_loading: optional boolean or null`

                            Defer loading for this member. Must resolve to the same value on every enabled member of the toolset.

                          - `enabled: optional boolean or null`

                            Whether this member is offered to the model. Default is per member, per the toolset's documentation. A member whose enabled resolves false is withheld from the served schema.

                        - `double_click: optional BetaComputerDoubleClickConfig or null`

                          `double_click`'s config overrides.

                          - `defer_loading: optional boolean or null`

                            Defer loading for this member. Must resolve to the same value on every enabled member of the toolset.

                          - `enabled: optional boolean or null`

                            Whether this member is offered to the model. Default is per member, per the toolset's documentation. A member whose enabled resolves false is withheld from the served schema.

                        - `hold_key: optional BetaComputerHoldKeyConfig or null`

                          `hold_key`'s config overrides.

                          - `defer_loading: optional boolean or null`

                            Defer loading for this member. Must resolve to the same value on every enabled member of the toolset.

                          - `enabled: optional boolean or null`

                            Whether this member is offered to the model. Default is per member, per the toolset's documentation. A member whose enabled resolves false is withheld from the served schema.

                        - `key: optional BetaComputerKeyConfig or null`

                          `key`'s config overrides.

                          - `defer_loading: optional boolean or null`

                            Defer loading for this member. Must resolve to the same value on every enabled member of the toolset.

                          - `enabled: optional boolean or null`

                            Whether this member is offered to the model. Default is per member, per the toolset's documentation. A member whose enabled resolves false is withheld from the served schema.

                        - `left_click: optional BetaComputerLeftClickConfig or null`

                          `left_click`'s config overrides.

                          - `defer_loading: optional boolean or null`

                            Defer loading for this member. Must resolve to the same value on every enabled member of the toolset.

                          - `enabled: optional boolean or null`

                            Whether this member is offered to the model. Default is per member, per the toolset's documentation. A member whose enabled resolves false is withheld from the served schema.

                        - `left_click_drag: optional BetaComputerLeftClickDragConfig or null`

                          `left_click_drag`'s config overrides.

                          - `defer_loading: optional boolean or null`

                            Defer loading for this member. Must resolve to the same value on every enabled member of the toolset.

                          - `enabled: optional boolean or null`

                            Whether this member is offered to the model. Default is per member, per the toolset's documentation. A member whose enabled resolves false is withheld from the served schema.

                        - `left_mouse_down: optional BetaComputerLeftMouseDownConfig or null`

                          `left_mouse_down`'s config overrides.

                          - `defer_loading: optional boolean or null`

                            Defer loading for this member. Must resolve to the same value on every enabled member of the toolset.

                          - `enabled: optional boolean or null`

                            Whether this member is offered to the model. Default is per member, per the toolset's documentation. A member whose enabled resolves false is withheld from the served schema.

                        - `left_mouse_up: optional BetaComputerLeftMouseUpConfig or null`

                          `left_mouse_up`'s config overrides.

                          - `defer_loading: optional boolean or null`

                            Defer loading for this member. Must resolve to the same value on every enabled member of the toolset.

                          - `enabled: optional boolean or null`

                            Whether this member is offered to the model. Default is per member, per the toolset's documentation. A member whose enabled resolves false is withheld from the served schema.

                        - `middle_click: optional BetaComputerMiddleClickConfig or null`

                          `middle_click`'s config overrides.

                          - `defer_loading: optional boolean or null`

                            Defer loading for this member. Must resolve to the same value on every enabled member of the toolset.

                          - `enabled: optional boolean or null`

                            Whether this member is offered to the model. Default is per member, per the toolset's documentation. A member whose enabled resolves false is withheld from the served schema.

                        - `mouse_move: optional BetaComputerMouseMoveConfig or null`

                          `mouse_move`'s config overrides.

                          - `defer_loading: optional boolean or null`

                            Defer loading for this member. Must resolve to the same value on every enabled member of the toolset.

                          - `enabled: optional boolean or null`

                            Whether this member is offered to the model. Default is per member, per the toolset's documentation. A member whose enabled resolves false is withheld from the served schema.

                        - `right_click: optional BetaComputerRightClickConfig or null`

                          `right_click`'s config overrides.

                          - `defer_loading: optional boolean or null`

                            Defer loading for this member. Must resolve to the same value on every enabled member of the toolset.

                          - `enabled: optional boolean or null`

                            Whether this member is offered to the model. Default is per member, per the toolset's documentation. A member whose enabled resolves false is withheld from the served schema.

                        - `screenshot: optional BetaComputerScreenshotConfig or null`

                          `screenshot`'s config overrides.

                          - `defer_loading: optional boolean or null`

                            Defer loading for this member. Must resolve to the same value on every enabled member of the toolset.

                          - `enabled: optional boolean or null`

                            Whether this member is offered to the model. Default is per member, per the toolset's documentation. A member whose enabled resolves false is withheld from the served schema.

                        - `scroll: optional BetaComputerScrollConfig or null`

                          `scroll`'s config overrides.

                          - `defer_loading: optional boolean or null`

                            Defer loading for this member. Must resolve to the same value on every enabled member of the toolset.

                          - `enabled: optional boolean or null`

                            Whether this member is offered to the model. Default is per member, per the toolset's documentation. A member whose enabled resolves false is withheld from the served schema.

                        - `triple_click: optional BetaComputerTripleClickConfig or null`

                          `triple_click`'s config overrides.

                          - `defer_loading: optional boolean or null`

                            Defer loading for this member. Must resolve to the same value on every enabled member of the toolset.

                          - `enabled: optional boolean or null`

                            Whether this member is offered to the model. Default is per member, per the toolset's documentation. A member whose enabled resolves false is withheld from the served schema.

                        - `wait: optional BetaComputerWaitConfig or null`

                          `wait`'s config overrides.

                          - `defer_loading: optional boolean or null`

                            Defer loading for this member. Must resolve to the same value on every enabled member of the toolset.

                          - `enabled: optional boolean or null`

                            Whether this member is offered to the model. Default is per member, per the toolset's documentation. A member whose enabled resolves false is withheld from the served schema.

                        - `zoom: optional BetaComputerZoomConfig or null`

                          `zoom`'s config overrides.

                          - `defer_loading: optional boolean or null`

                            Defer loading for this member. Must resolve to the same value on every enabled member of the toolset.

                          - `enabled: optional boolean or null`

                            Whether this member is offered to the model. Default is per member, per the toolset's documentation. A member whose enabled resolves false is withheld from the served schema.

                    - `BetaToolTextEditor20250124 object`

                      - `type: "text_editor_20250124"`

                      - `name: "str_replace_editor"`

                        Name of the tool.

                        This is how the tool will be called by the model and in `tool_use` blocks.

                      - `allowed_callers: optional array of "direct" or "code_execution_20250825" or "code_execution_20260120" or "code_execution_20260521"`

                        - `"direct"`

                        - `"code_execution_20250825"`

                        - `"code_execution_20260120"`

                        - `"code_execution_20260521"`

                      - `cache_control: optional BetaCacheControlEphemeral or null`

                        Create a cache control breakpoint at this content block.

                      - `defer_loading: optional boolean`

                        If true, tool will not be included in initial system prompt. Only loaded when returned via tool_reference from tool search.

                      - `input_examples: optional array of map[unknown]`

                      - `strict: optional boolean`

                        When true, guarantees schema validation on tool names and inputs

                    - `BetaToolTextEditor20250429 object`

                      - `type: "text_editor_20250429"`

                      - `name: "str_replace_based_edit_tool"`

                        Name of the tool.

                        This is how the tool will be called by the model and in `tool_use` blocks.

                      - `allowed_callers: optional array of "direct" or "code_execution_20250825" or "code_execution_20260120" or "code_execution_20260521"`

                        - `"direct"`

                        - `"code_execution_20250825"`

                        - `"code_execution_20260120"`

                        - `"code_execution_20260521"`

                      - `cache_control: optional BetaCacheControlEphemeral or null`

                        Create a cache control breakpoint at this content block.

                      - `defer_loading: optional boolean`

                        If true, tool will not be included in initial system prompt. Only loaded when returned via tool_reference from tool search.

                      - `input_examples: optional array of map[unknown]`

                      - `strict: optional boolean`

                        When true, guarantees schema validation on tool names and inputs

                    - `BetaToolTextEditor20250728 object`

                      - `type: "text_editor_20250728"`

                      - `name: "str_replace_based_edit_tool"`

                        Name of the tool.

                        This is how the tool will be called by the model and in `tool_use` blocks.

                      - `allowed_callers: optional array of "direct" or "code_execution_20250825" or "code_execution_20260120" or "code_execution_20260521"`

                        - `"direct"`

                        - `"code_execution_20250825"`

                        - `"code_execution_20260120"`

                        - `"code_execution_20260521"`

                      - `cache_control: optional BetaCacheControlEphemeral or null`

                        Create a cache control breakpoint at this content block.

                      - `defer_loading: optional boolean`

                        If true, tool will not be included in initial system prompt. Only loaded when returned via tool_reference from tool search.

                      - `input_examples: optional array of map[unknown]`

                      - `max_characters: optional number or null`

                        Maximum number of characters to display when viewing a file. If not specified, defaults to displaying the full file.

                        minimum: 1

                      - `strict: optional boolean`

                        When true, guarantees schema validation on tool names and inputs

                    - `BetaWebSearchTool20250305 object`

                      - `type: "web_search_20250305"`

                      - `name: "web_search"`

                        Name of the tool.

                        This is how the tool will be called by the model and in `tool_use` blocks.

                      - `allowed_callers: optional array of "direct" or "code_execution_20250825" or "code_execution_20260120" or "code_execution_20260521"`

                        - `"direct"`

                        - `"code_execution_20250825"`

                        - `"code_execution_20260120"`

                        - `"code_execution_20260521"`

                      - `allowed_domains: optional array of string or null`

                        If provided, only these domains will be included in results. Cannot be used alongside `blocked_domains`.

                      - `blocked_domains: optional array of string or null`

                        If provided, these domains will never appear in results. Cannot be used alongside `allowed_domains`.

                      - `cache_control: optional BetaCacheControlEphemeral or null`

                        Create a cache control breakpoint at this content block.

                      - `defer_loading: optional boolean`

                        If true, tool will not be included in initial system prompt. Only loaded when returned via tool_reference from tool search.

                      - `max_uses: optional number or null`

                        Maximum number of times the tool can be used in the API request.

                        minimum: 1

                      - `strict: optional boolean`

                        When true, guarantees schema validation on tool names and inputs

                      - `user_location: optional BetaUserLocation or null`

                        Parameters for the user's location. Used to provide more relevant search results.

                        - `type: "approximate"`

                        - `city: optional string or null`

                          The city of the user.

                          minLength: 1, maxLength: 255

                        - `country: optional string or null`

                          The two letter [ISO country code](https://en.wikipedia.org/wiki/ISO_3166-1_alpha-2) of the user.

                          minLength: 2, maxLength: 2

                        - `region: optional string or null`

                          The region of the user.

                          minLength: 1, maxLength: 255

                        - `timezone: optional string or null`

                          The [IANA timezone](https://nodatime.org/TimeZones) of the user.

                          minLength: 1, maxLength: 255

                    - `BetaWebFetchTool20250910 object`

                      - `type: "web_fetch_20250910"`

                      - `name: "web_fetch"`

                        Name of the tool.

                        This is how the tool will be called by the model and in `tool_use` blocks.

                      - `allowed_callers: optional array of "direct" or "code_execution_20250825" or "code_execution_20260120" or "code_execution_20260521"`

                        - `"direct"`

                        - `"code_execution_20250825"`

                        - `"code_execution_20260120"`

                        - `"code_execution_20260521"`

                      - `allowed_domains: optional array of string or null`

                        List of domains to allow fetching from

                      - `blocked_domains: optional array of string or null`

                        List of domains to block fetching from

                      - `cache_control: optional BetaCacheControlEphemeral or null`

                        Create a cache control breakpoint at this content block.

                      - `citations: optional BetaCitationsConfigParam or null`

                        Citations configuration for fetched documents. Citations are disabled by default.

                      - `defer_loading: optional boolean`

                        If true, tool will not be included in initial system prompt. Only loaded when returned via tool_reference from tool search.

                      - `max_content_tokens: optional number or null`

                        Maximum number of tokens used by including web page text content in the context. The limit is approximate and does not apply to binary content such as PDFs.

                        minimum: 1

                      - `max_uses: optional number or null`

                        Maximum number of times the tool can be used in the API request.

                        minimum: 1

                      - `strict: optional boolean`

                        When true, guarantees schema validation on tool names and inputs

                      - `url_sources: optional BetaWebFetchURLSources or null`

                        Which sources contribute to the set of URLs the tool may fetch. Omitted means every source.

                        - `client_tool_results: optional BetaWebFetchURLSourceAll or BetaWebFetchURLSourceNone or BetaWebFetchURLSourceOnly or BetaWebFetchURLSourceExcept`

                          Which client tools' results contribute fetchable URLs: "all", "none", or an only or except list of client tool names from tools[].

                          - `BetaWebFetchURLSourceAll object`

                            The `url_sources` variant under which a source contributes in
                            full: every result of the tool filter's source, or all user input.

                            - `type: "all"`

                          - `BetaWebFetchURLSourceNone object`

                            The `url_sources` variant under which a source contributes nothing:
                            no result of the tool filter's source, or no user input.

                            - `type: "none"`

                          - `BetaWebFetchURLSourceOnly object`

                            The tool filter variant under which only the named tools' results
                            contribute.

                            - `type: "only"`

                            - `tools: array of BetaWebFetchURLSourceToolReference`

                              - `type: "tool_reference"`

                              - `name: string`

                          - `BetaWebFetchURLSourceExcept object`

                            The tool filter variant under which every result but the named
                            tools' contributes.

                            - `type: "except"`

                            - `tools: array of BetaWebFetchURLSourceToolReference`

                              - `type: "tool_reference"`

                              - `name: string`

                        - `server_tool_results: optional BetaWebFetchURLSourceAll or BetaWebFetchURLSourceNone or BetaWebFetchURLSourceOnly or BetaWebFetchURLSourceExcept`

                          Which server tools' results contribute fetchable URLs: "all", "none", or an only or except list of server tool names from tools[]; only web_search and web_fetch results ever contribute.

                          - `BetaWebFetchURLSourceAll object`

                            The `url_sources` variant under which a source contributes in
                            full: every result of the tool filter's source, or all user input.

                          - `BetaWebFetchURLSourceNone object`

                            The `url_sources` variant under which a source contributes nothing:
                            no result of the tool filter's source, or no user input.

                          - `BetaWebFetchURLSourceOnly object`

                            The tool filter variant under which only the named tools' results
                            contribute.

                          - `BetaWebFetchURLSourceExcept object`

                            The tool filter variant under which every result but the named
                            tools' contributes.

                        - `user_input: optional BetaWebFetchURLSourceAll or BetaWebFetchURLSourceNone`

                          Whether URLs in user messages are fetchable: "all" or "none".

                          - `BetaWebFetchURLSourceAll object`

                            The `url_sources` variant under which a source contributes in
                            full: every result of the tool filter's source, or all user input.

                          - `BetaWebFetchURLSourceNone object`

                            The `url_sources` variant under which a source contributes nothing:
                            no result of the tool filter's source, or no user input.

                    - `BetaWebSearchTool20260209 object`

                      - `type: "web_search_20260209"`

                      - `name: "web_search"`

                        Name of the tool.

                        This is how the tool will be called by the model and in `tool_use` blocks.

                      - `allowed_callers: optional array of "direct" or "code_execution_20250825" or "code_execution_20260120" or "code_execution_20260521"`

                        - `"direct"`

                        - `"code_execution_20250825"`

                        - `"code_execution_20260120"`

                        - `"code_execution_20260521"`

                      - `allowed_domains: optional array of string or null`

                        If provided, only these domains will be included in results. Cannot be used alongside `blocked_domains`.

                      - `blocked_domains: optional array of string or null`

                        If provided, these domains will never appear in results. Cannot be used alongside `allowed_domains`.

                      - `cache_control: optional BetaCacheControlEphemeral or null`

                        Create a cache control breakpoint at this content block.

                      - `defer_loading: optional boolean`

                        If true, tool will not be included in initial system prompt. Only loaded when returned via tool_reference from tool search.

                      - `max_uses: optional number or null`

                        Maximum number of times the tool can be used in the API request.

                        minimum: 1

                      - `strict: optional boolean`

                        When true, guarantees schema validation on tool names and inputs

                      - `user_location: optional BetaUserLocation or null`

                        Parameters for the user's location. Used to provide more relevant search results.

                    - `BetaWebFetchTool20260209 object`

                      - `type: "web_fetch_20260209"`

                      - `name: "web_fetch"`

                        Name of the tool.

                        This is how the tool will be called by the model and in `tool_use` blocks.

                      - `allowed_callers: optional array of "direct" or "code_execution_20250825" or "code_execution_20260120" or "code_execution_20260521"`

                        - `"direct"`

                        - `"code_execution_20250825"`

                        - `"code_execution_20260120"`

                        - `"code_execution_20260521"`

                      - `allowed_domains: optional array of string or null`

                        List of domains to allow fetching from

                      - `blocked_domains: optional array of string or null`

                        List of domains to block fetching from

                      - `cache_control: optional BetaCacheControlEphemeral or null`

                        Create a cache control breakpoint at this content block.

                      - `citations: optional BetaCitationsConfigParam or null`

                        Citations configuration for fetched documents. Citations are disabled by default.

                      - `defer_loading: optional boolean`

                        If true, tool will not be included in initial system prompt. Only loaded when returned via tool_reference from tool search.

                      - `max_content_tokens: optional number or null`

                        Maximum number of tokens used by including web page text content in the context. The limit is approximate and does not apply to binary content such as PDFs.

                        minimum: 1

                      - `max_uses: optional number or null`

                        Maximum number of times the tool can be used in the API request.

                        minimum: 1

                      - `strict: optional boolean`

                        When true, guarantees schema validation on tool names and inputs

                      - `url_sources: optional BetaWebFetchURLSources or null`

                        Which sources contribute to the set of URLs the tool may fetch. Omitted means every source.

                    - `BetaWebFetchTool20260309 object`

                      Web fetch tool with use_cache parameter for bypassing cached content.

                      - `type: "web_fetch_20260309"`

                      - `name: "web_fetch"`

                        Name of the tool.

                        This is how the tool will be called by the model and in `tool_use` blocks.

                      - `allowed_callers: optional array of "direct" or "code_execution_20250825" or "code_execution_20260120" or "code_execution_20260521"`

                        - `"direct"`

                        - `"code_execution_20250825"`

                        - `"code_execution_20260120"`

                        - `"code_execution_20260521"`

                      - `allowed_domains: optional array of string or null`

                        List of domains to allow fetching from

                      - `blocked_domains: optional array of string or null`

                        List of domains to block fetching from

                      - `cache_control: optional BetaCacheControlEphemeral or null`

                        Create a cache control breakpoint at this content block.

                      - `citations: optional BetaCitationsConfigParam or null`

                        Citations configuration for fetched documents. Citations are disabled by default.

                      - `defer_loading: optional boolean`

                        If true, tool will not be included in initial system prompt. Only loaded when returned via tool_reference from tool search.

                      - `max_content_tokens: optional number or null`

                        Maximum number of tokens used by including web page text content in the context. The limit is approximate and does not apply to binary content such as PDFs.

                        minimum: 1

                      - `max_uses: optional number or null`

                        Maximum number of times the tool can be used in the API request.

                        minimum: 1

                      - `strict: optional boolean`

                        When true, guarantees schema validation on tool names and inputs

                      - `url_sources: optional BetaWebFetchURLSources or null`

                        Which sources contribute to the set of URLs the tool may fetch. Omitted means every source.

                      - `use_cache: optional boolean`

                        Whether to use cached content. Set to false to bypass the cache and fetch fresh content. Only set to false when the user explicitly requests fresh content or when fetching rapidly-changing sources.

                    - `BetaWebSearchTool20260318 object`

                      - `type: "web_search_20260318"`

                      - `name: "web_search"`

                        Name of the tool.

                        This is how the tool will be called by the model and in `tool_use` blocks.

                      - `allowed_callers: optional array of "direct" or "code_execution_20250825" or "code_execution_20260120" or "code_execution_20260521"`

                        - `"direct"`

                        - `"code_execution_20250825"`

                        - `"code_execution_20260120"`

                        - `"code_execution_20260521"`

                      - `allowed_domains: optional array of string or null`

                        If provided, only these domains will be included in results. Cannot be used alongside `blocked_domains`.

                      - `blocked_domains: optional array of string or null`

                        If provided, these domains will never appear in results. Cannot be used alongside `allowed_domains`.

                      - `cache_control: optional BetaCacheControlEphemeral or null`

                        Create a cache control breakpoint at this content block.

                      - `defer_loading: optional boolean`

                        If true, tool will not be included in initial system prompt. Only loaded when returned via tool_reference from tool search.

                      - `max_uses: optional number or null`

                        Maximum number of times the tool can be used in the API request.

                        minimum: 1

                      - `response_inclusion: optional "full" or "excluded"`

                        How this tool's result blocks appear in the API response when the result was consumed by a completed code_execution call in the same turn. 'full' returns the complete content (default). 'excluded' drops the nested server_tool_use and result block pair entirely. Results from direct calls, or from code_execution calls that paused before completing, are always returned in full so they can be sent back on the next turn.

                        - `"full"`

                        - `"excluded"`

                      - `strict: optional boolean`

                        When true, guarantees schema validation on tool names and inputs

                      - `user_location: optional BetaUserLocation or null`

                        Parameters for the user's location. Used to provide more relevant search results.

                    - `BetaWebFetchTool20260318 object`

                      - `type: "web_fetch_20260318"`

                      - `name: "web_fetch"`

                        Name of the tool.

                        This is how the tool will be called by the model and in `tool_use` blocks.

                      - `allowed_callers: optional array of "direct" or "code_execution_20250825" or "code_execution_20260120" or "code_execution_20260521"`

                        - `"direct"`

                        - `"code_execution_20250825"`

                        - `"code_execution_20260120"`

                        - `"code_execution_20260521"`

                      - `allowed_domains: optional array of string or null`

                        List of domains to allow fetching from

                      - `blocked_domains: optional array of string or null`

                        List of domains to block fetching from

                      - `cache_control: optional BetaCacheControlEphemeral or null`

                        Create a cache control breakpoint at this content block.

                      - `citations: optional BetaCitationsConfigParam or null`

                        Citations configuration for fetched documents. Citations are disabled by default.

                      - `defer_loading: optional boolean`

                        If true, tool will not be included in initial system prompt. Only loaded when returned via tool_reference from tool search.

                      - `max_content_tokens: optional number or null`

                        Maximum number of tokens used by including web page text content in the context. The limit is approximate and does not apply to binary content such as PDFs.

                        minimum: 1

                      - `max_uses: optional number or null`

                        Maximum number of times the tool can be used in the API request.

                        minimum: 1

                      - `response_inclusion: optional "full" or "excluded"`

                        How this tool's result blocks appear in the API response when the result was consumed by a completed code_execution call in the same turn. 'full' returns the complete content (default). 'excluded' drops the nested server_tool_use and result block pair entirely. Results from direct calls, or from code_execution calls that paused before completing, are always returned in full so they can be sent back on the next turn.

                        - `"full"`

                        - `"excluded"`

                      - `strict: optional boolean`

                        When true, guarantees schema validation on tool names and inputs

                      - `url_sources: optional BetaWebFetchURLSources or null`

                        Which sources contribute to the set of URLs the tool may fetch. Omitted means every source.

                      - `use_cache: optional boolean`

                        Whether to use cached content. Set to false to bypass the cache and fetch fresh content. Only set to false when the user explicitly requests fresh content or when fetching rapidly-changing sources.

                    - `BetaAdvisorTool20260301 object`

                      - `type: "advisor_20260301"`

                      - `model: Model`

                        The model that will complete your prompt.

                        See [models](https://docs.anthropic.com/en/docs/models-overview) for additional details and options.

                        - `"claude-opus-5-6"`

                          Powerful intelligence for coding, knowledge work, and long-running agents

                        - `"claude-sonnet-5-6"`

                          Efficient model for coding and agents

                        - `"claude-fable-5-2"`

                          Built for the most ambitious work in coding, enterprise workflows, and the sciences

                        - `"claude-mythos-5-2"`

                          Built for the most demanding cybersecurity and life sciences research, available through verification programs

                        - `"claude-haiku-5-5"`

                          Fastest model for high-volume, real-time tasks

                        - `"claude-sonnet-5-5"`

                          Efficient model for coding and agents

                        - `"claude-fable-5-1"`

                          Frontier intelligence for ambitious tasks across coding, scientific discovery, and enterprise workflows

                        - `"claude-opus-5-5"`

                          Powerful intelligence for coding, knowledge work, and long-running agents

                        - `"claude-mythos-5-1"`

                          Our most capable model for cybersecurity and biology research, available through trusted access programs

                        - `"claude-sonnet-5"`

                          Efficient model for coding and agents

                        - `"claude-fable-5"`

                          Next generation of intelligence for the hardest knowledge work and coding problems

                        - `"claude-mythos-5"`

                          Most capable model for cybersecurity and biology research

                        - `"claude-opus-5"`

                          Powerful intelligence for long-running agents and coding

                        - `"claude-opus-4-8"`

                          Powerful intelligence for long-running agents and coding

                        - `"claude-opus-4-7"`

                          Powerful intelligence for long-running agents and coding

                        - `"claude-opus-4-6"`

                          Powerful intelligence for long-running agents and coding

                        - `"claude-sonnet-4-6"`

                          Best combination of speed and intelligence

                        - `"claude-haiku-4-5"`

                        - `"claude-haiku-4-5-20251001"`

                        - `"claude-opus-4-5"`

                          **Deprecated**: Will reach end-of-life on January 22, 2027. Please migrate to claude-opus-5-5. Visit https://docs.anthropic.com/en/docs/resources/model-deprecations for more information.

                          Powerful intelligence for long-running agents and coding

                        - `"claude-opus-4-5-20251101"`

                          **Deprecated**: Will reach end-of-life on January 22, 2027. Please migrate to claude-opus-5-5. Visit https://docs.anthropic.com/en/docs/resources/model-deprecations for more information.

                          Powerful intelligence for long-running agents and coding

                        - `string`

                      - `name: "advisor"`

                        Name of the tool.

                        This is how the tool will be called by the model and in `tool_use` blocks.

                      - `allowed_callers: optional array of "direct" or "code_execution_20250825" or "code_execution_20260120" or "code_execution_20260521"`

                        - `"direct"`

                        - `"code_execution_20250825"`

                        - `"code_execution_20260120"`

                        - `"code_execution_20260521"`

                      - `cache_control: optional BetaCacheControlEphemeral or null`

                        Create a cache control breakpoint at this content block.

                      - `caching: optional BetaCacheControlEphemeral or null`

                        Caching for the advisor's own prompt. When set, each advisor call writes a cache entry at the given TTL so subsequent calls in the same conversation read the stable prefix. When omitted, the advisor prompt is not cached.

                      - `defer_loading: optional boolean`

                        If true, tool will not be included in initial system prompt. Only loaded when returned via tool_reference from tool search.

                      - `max_tokens: optional number or null`

                        Bounds the advisor's total output (thinking + text) per call. When the advisor hits this cap, the returned advisor_result or advisor_redacted_result block carries stop_reason='max_tokens', and a truncation note is appended to the advice text the worker model sees (inside the encrypted blob in redacted mode). When set, the API also passes the advisor its remaining-token budget, so the advisor shapes its output toward the cap. When omitted, the advisor model's default output cap applies and the API doesn't pass a budget.

                        minimum: 1024

                      - `max_uses: optional number or null`

                        Maximum number of times the tool can be used in the API request.

                        minimum: 1

                      - `strict: optional boolean`

                        When true, guarantees schema validation on tool names and inputs

                    - `BetaToolSearchToolBM25_20251119 object`

                      - `type: "tool_search_tool_bm25_20251119" or "tool_search_tool_bm25"`

                        - `"tool_search_tool_bm25_20251119"`

                        - `"tool_search_tool_bm25"`

                      - `name: "tool_search_tool_bm25"`

                        Name of the tool.

                        This is how the tool will be called by the model and in `tool_use` blocks.

                      - `allowed_callers: optional array of "direct" or "code_execution_20250825" or "code_execution_20260120" or "code_execution_20260521"`

                        - `"direct"`

                        - `"code_execution_20250825"`

                        - `"code_execution_20260120"`

                        - `"code_execution_20260521"`

                      - `cache_control: optional BetaCacheControlEphemeral or null`

                        Create a cache control breakpoint at this content block.

                      - `defer_loading: optional boolean`

                        If true, tool will not be included in initial system prompt. Only loaded when returned via tool_reference from tool search.

                      - `strict: optional boolean`

                        When true, guarantees schema validation on tool names and inputs

                    - `BetaToolSearchToolRegex20251119 object`

                      - `type: "tool_search_tool_regex_20251119" or "tool_search_tool_regex"`

                        - `"tool_search_tool_regex_20251119"`

                        - `"tool_search_tool_regex"`

                      - `name: "tool_search_tool_regex"`

                        Name of the tool.

                        This is how the tool will be called by the model and in `tool_use` blocks.

                      - `allowed_callers: optional array of "direct" or "code_execution_20250825" or "code_execution_20260120" or "code_execution_20260521"`

                        - `"direct"`

                        - `"code_execution_20250825"`

                        - `"code_execution_20260120"`

                        - `"code_execution_20260521"`

                      - `cache_control: optional BetaCacheControlEphemeral or null`

                        Create a cache control breakpoint at this content block.

                      - `defer_loading: optional boolean`

                        If true, tool will not be included in initial system prompt. Only loaded when returned via tool_reference from tool search.

                      - `strict: optional boolean`

                        When true, guarantees schema validation on tool names and inputs

                    - `BetaMCPToolset object`

                      Configuration for a group of tools from an MCP server.

                      Allows configuring enabled status and defer_loading for all tools
                      from an MCP server, with optional per-tool overrides.

                      - `type: "mcp_toolset"`

                      - `mcp_server_name: string`

                        Name of the MCP server to configure tools for

                        minLength: 1, maxLength: 255

                      - `cache_control: optional BetaCacheControlEphemeral or null`

                        Create a cache control breakpoint at this content block.

                      - `configs: optional map[BetaMCPToolConfig] or null`

                        Configuration overrides for specific tools, keyed by tool name

                        - `defer_loading: optional boolean`

                        - `enabled: optional boolean`

                      - `default_config: optional BetaMCPToolDefaultConfig`

                        Default configuration applied to all tools from this server

                        - `defer_loading: optional boolean`

                        - `enabled: optional boolean`

                      - `tools: optional array of BetaMCPToolParam or null`

                        The server's tool listing, pinned: when present, the server is not asked for its tools before sampling and exactly these entries, with `default_config` and `configs` applied, are the toolset's tools. Copy it from the `mcp_tool_listing` block of an earlier response.

                        - `input_schema: map[unknown]`

                          The tool's input schema as the MCP server lists it, verbatim.

                        - `name: string`

                          The tool's name as the MCP server lists it (not prefixed with the server name).

                          minLength: 1

                        - `description: optional string or null`

                          The tool's description as the MCP server lists it.

                    - `BetaWaitTool20261101 object`

                      The tool that the model calls when it has nothing to do until a running
                      tool call has a result.

                      Declare it from the first request of a conversation, so that `tools` does not
                      change midway. A request must declare it once `messages` holds a `tool_result`
                      whose `status` is `running`, or a later result for the same call.

                      The API does not wait. After a `wait` call, send your next request when a
                      result is ready, or when any `timeout_seconds` in the `wait` call's input or
                      your `max_wait_seconds` has passed. In that request, answer the `wait` call
                      with a `tool_result` of its own, and send each ready result as a `tool_result`
                      with the `tool_use_id` of the call that it belongs to.

                      - `type: "wait_20261101"`

                      - `name: "wait"`

                        Name of the tool.

                        This is how the tool will be called by the model and in `tool_use` blocks.

                      - `cache_control: optional BetaCacheControlEphemeral or null`

                        Create a cache control breakpoint at this content block.

                      - `max_wait_seconds: optional number`

                        The longest that one wait may last, in seconds. The model is told this limit. The API does not enforce it, so your code must end the wait.

                        minimum: 1, maximum: 86400

              - `cache_control: optional BetaCacheControlEphemeral or null`

                Create a cache control breakpoint at this content block.

            - `BetaRequestToolRemovalBlock object`

              Mid-conversation directive to withdraw a tool.

              `tool` references a tool (or MCP toolset) by name: one declared in the
              request's `tools` or defined earlier in `messages`. It is no longer
              offered to the model from this point in the conversation onward.

              - `type: "tool_removal"`

              - `tool: BetaToolChangeToolReference or BetaToolChangeMCPToolReference or BetaToolChangeMCPToolsetReference`

                - `BetaToolChangeToolReference object`

                  Reference to a single tool, by the name the model uses to call it: a
                  tool declared in `tools` or defined by an earlier `tool_addition`
                  block. Does not accept the composed `{server}_{name}` form the server
                  assigns to MCP-resolved tools; use `mcp_tool_reference` or
                  `mcp_toolset_reference` for those.

                - `BetaToolChangeMCPToolReference object`

                  Reference to a single MCP tool by its server and remote name; the
                  same `server_name`/`name` pair `mcp_tool_use` carries.

                - `BetaToolChangeMCPToolsetReference object`

                  Reference to every tool in the named MCP server's toolset.

              - `cache_control: optional BetaCacheControlEphemeral or null`

                Create a cache control breakpoint at this content block.

        - `BetaRequestToolAdditionBlock object`

          Mid-conversation directive to make a tool available.

          `tool` is a reference to a tool (or MCP toolset) declared in the
          request's `tools`. Under the `inline-tools-2026-09-15` beta it may
          instead be a reference to a tool defined earlier in `messages`, or a
          `tool_definition` object that carries an inline tool definition in
          `definition` (the same object a `tools` entry holds). An `mcp_toolset`
          definition also requires `mcp-client-2026-09-15` or a later MCP beta. The tool is
          offered to the model from this point in the conversation onward.

        - `BetaRequestToolRemovalBlock object`

          Mid-conversation directive to withdraw a tool.

          `tool` references a tool (or MCP toolset) by name: one declared in the
          request's `tools` or defined earlier in `messages`. It is no longer
          offered to the model from this point in the conversation onward.

        - `BetaMCPToolListingBlockParam object`

          The tool listing an MCP server returned while an earlier response was
          produced, as that response carried it. Send the assistant message back
          unchanged, this block included, and the server uses this listing for the
          matching `mcp_toolset` instead of asking the MCP server again.

          - `type: "mcp_tool_listing"`

          - `mcp_server_name: string`

            The name of the MCP server this listing came from, as `mcp_servers` declares it.

            minLength: 1, maxLength: 255

          - `tools: array of BetaMCPToolParam`

            The server's tools, exactly as the response listed them.

            - `input_schema: map[unknown]`

              The tool's input schema as the MCP server lists it, verbatim.

            - `name: string`

              The tool's name as the MCP server lists it (not prefixed with the server name).

              minLength: 1

            - `description: optional string or null`

              The tool's description as the MCP server lists it.

        - `BetaFallbackBlockParam object`

          A `fallback` block echoed back from a prior response.

          Accepted in `messages[].content` and not rendered into the prompt; not
          validated against the request's `fallbacks` chain or top-level `model`.

          When you send the assistant turn back, keep this block in its
          original position. The block marks the boundary between content produced
          before and after a fallback hop, and the server relies on that boundary
          to validate the turn: when thinking runs flank the boundary, omitting
          the block merges them into one span the server cannot validate (the
          request is rejected), and moving it into the middle of a single run is
          likewise rejected; between non-thinking blocks the block's placement has
          no effect on thinking validation.

          Some blocks from before the turn's final `fallback` block must be left
          out when you send the turn back, and no `tool_result` is sent for a
          `tool_use` block you left out.

          See the [refusals and fallback guide](https://platform.claude.com/docs/en/build-with-claude/refusals-and-fallback?sdk=http#continuing-the-conversation) to learn which blocks to keep.

          - `type: "fallback"`

          - `from: BetaFallbackInfoParam`

            Identifies one hop of a fallback transition.

            - `model: Model`

              The model that will complete your prompt.

              See [models](https://docs.anthropic.com/en/docs/models-overview) for additional details and options.

          - `to: BetaFallbackInfoParam`

            Identifies one hop of a fallback transition.

          - `trigger: optional unknown`

            The response block's `trigger`, echoed verbatim. Accepted and ignored by the server; any object or `null` is allowed.

    - `role: "user"`

  - `BetaAssistantMessageParam object`

    - `content: BetaMessageContentParam`

    - `role: "assistant"`

  - `BetaSystemMessageParam object`

    - `role: "system"`

    - `clear_at: optional "next_user_message" or "never" or null`

      How long this system message's text stays in front of the model. `"never"` (the default) renders it on every request that includes it. `"next_user_message"` renders it only for the user turn it follows: once a later `role: "user"` message exists in `messages` the message stays in the array (send it unchanged) but is no longer shown to the model. Only permitted on `role: "system"` messages.

      - `"next_user_message"`

      - `"never"`

    - `content: optional string or array of BetaTextBlockParam or BetaRequestToolAdditionBlock or BetaRequestToolRemovalBlock`

      - `string`

      - `Blocks = array of BetaTextBlockParam or BetaRequestToolAdditionBlock or BetaRequestToolRemovalBlock`

        - `BetaTextBlockParam object`

        - `BetaRequestToolAdditionBlock object`

          Mid-conversation directive to make a tool available.

          `tool` is a reference to a tool (or MCP toolset) declared in the
          request's `tools`. Under the `inline-tools-2026-09-15` beta it may
          instead be a reference to a tool defined earlier in `messages`, or a
          `tool_definition` object that carries an inline tool definition in
          `definition` (the same object a `tools` entry holds). An `mcp_toolset`
          definition also requires `mcp-client-2026-09-15` or a later MCP beta. The tool is
          offered to the model from this point in the conversation onward.

        - `BetaRequestToolRemovalBlock object`

          Mid-conversation directive to withdraw a tool.

          `tool` references a tool (or MCP toolset) by name: one declared in the
          request's `tools` or defined earlier in `messages`. It is no longer
          offered to the model from this point in the conversation onward.

    - `output_config: optional BetaSystemMessageOutputConfig or null`

      Per-message output configuration on a role:"system" input message.

      Fields here apply per-turn; `format` remains top-level only. An
      empty `{}` is accepted on a message that carries content; a message
      with neither content nor output_config fields is rejected.

      - `effort: optional "low" or "medium" or "high" or 2 more or null`

        How much effort the model should put into its response. Higher effort levels may result in more thorough analysis but take longer.

        Valid values are `low`, `medium`, `high`, `xhigh`, or `max`.

        - `"low"`

        - `"medium"`

        - `"high"`

        - `"xhigh"`

        - `"max"`

- `model: Model`

  The model that will complete your prompt.

  See [models](https://docs.anthropic.com/en/docs/models-overview) for additional details and options.

- `billing_policy: optional BetaBillingPolicy or null`

  Declares which organization is billed for this request. `{"type": "billing_policy", "bill_to": "user_profile"}` bills the customer behind the user profile named in the `anthropic-user-profile-id` header, instead of your organization. If that customer has not linked an Anthropic organization to the profile, or has not allowed your organization to bill it, the request is rejected rather than billed to you. Omit the field, or send `"bill_to": "self"` (the default), to be billed as usual.

  Message Batches does not currently support billing the customer behind a user profile. In a batch, omit the field or send `"bill_to": "self"`. A request in a batch that sets `"bill_to": "user_profile"` gets an `errored` result with an `invalid_request_error`, nobody is billed for it, and the batch's other requests run as usual.

  - `type: "billing_policy"`

  - `bill_to: optional BetaBillTo`

    Who is billed. `self`, the default, bills your organization, as if `billing_policy` were omitted. `user_profile` bills the customer behind the user profile the request names; if that customer has not linked an Anthropic organization to the profile, or has not allowed your organization to bill it, the request is rejected rather than billed to you.

    - `"self"`

    - `"user_profile"`

- `cache_control: optional BetaCacheControlEphemeral or null`

  Top-level cache control automatically applies a cache_control marker to the last cacheable block in the request.

- `compaction: optional BetaCompactionConfig or null`

  Compaction configuration.

  When set on `POST /v1/messages`, the request is a compaction request: the conversation in `messages` is summarized and the response holds only the resulting `compaction` block (`stop_reason` `"compaction"`), which later requests send first in `messages` in place of the messages it summarizes. `POST /v1/messages/count_tokens` accepts this parameter and ignores it: the count it returns is for the conversation in `messages` as sent. Cannot be combined with `context_management`.

  - `type: "summarize"`

  - `instructions: optional string or null`

    Replaces the server's default summarization prompt for this request. An empty or whitespace-only value counts as absent.

    maxLength: 16384

- `container: optional BetaContainerParams or string or null`

  Container identifier for reuse across requests.

  - `BetaContainerParams object`

    Container parameters with skills to be loaded.

    - `id: optional string or null`

      Container id

    - `skills: optional array of BetaSkillParams or null`

      List of skills to load in the container

      maxItems: 20

      - `type: "anthropic" or "custom"`

        Type of skill - either 'anthropic' (built-in) or 'custom' (user-defined)

        - `"anthropic"`

        - `"custom"`

      - `skill_id: string`

        Skill ID

        minLength: 1, maxLength: 64

      - `version: optional string`

        Skill version or 'latest' for most recent version

        minLength: 1, maxLength: 64

  - `string`

- `context_management: optional BetaContextManagementConfig or null`

  Context management configuration.

  This allows you to control how Claude manages context across multiple requests, such as whether to clear function results or not.

  - `edits: optional array of BetaClearToolUses20250919Edit or BetaClearThinking20251015Edit or BetaCompact20260112Edit`

    List of context management edits to apply

    - `BetaClearToolUses20250919Edit object`

      - `type: "clear_tool_uses_20250919"`

      - `clear_at_least: optional BetaInputTokensClearAtLeast or null`

        Minimum number of tokens that must be cleared when triggered. Context will only be modified if at least this many tokens can be removed.

        - `type: "input_tokens"`

        - `value: number`

          minimum: 0

      - `clear_tool_inputs: optional boolean or array of string or null`

        Whether to clear all tool inputs (bool) or specific tool inputs to clear (list)

        - `boolean`

        - `array of string`

      - `exclude_tools: optional array of string or null`

        Tool names whose uses are preserved from clearing

      - `keep: optional BetaToolUsesKeep`

        Number of tool uses to retain in the conversation

        - `type: "tool_uses"`

        - `value: number`

          minimum: 0

      - `trigger: optional BetaInputTokensTrigger or BetaToolUsesTrigger`

        Condition that triggers the context management strategy

        - `BetaInputTokensTrigger object`

          - `type: "input_tokens"`

          - `value: number`

            minimum: 1

        - `BetaToolUsesTrigger object`

          - `type: "tool_uses"`

          - `value: number`

            minimum: 1

    - `BetaClearThinking20251015Edit object`

      - `type: "clear_thinking_20251015"`

      - `keep: optional BetaThinkingTurns or BetaAllThinkingTurns or "all"`

        Number of most recent assistant turns to keep thinking blocks for. Older turns will have their thinking blocks removed.

        - `BetaThinkingTurns object`

          - `type: "thinking_turns"`

          - `value: number`

            minimum: 1

        - `BetaAllThinkingTurns object`

          - `type: "all"`

        - `"all"`

    - `BetaCompact20260112Edit object`

      Automatically compact older context when reaching the configured trigger threshold.

      - `type: "compact_20260112"`

      - `instructions: optional string or null`

        Additional instructions for summarization.

      - `pause_after_compaction: optional boolean`

        Whether to pause after compaction and return the compaction block to the user.

      - `trigger: optional BetaInputTokensTrigger or null`

        When to trigger compaction. Defaults to 150000 input tokens.

- `diagnostics: optional BetaDiagnosticsParam or null`

  Request-level diagnostics. Supply `previous_message_id` to have the response include `diagnostics.cache_miss_reason` explaining any prompt-cache divergence from that prior request.

  - `previous_message_id: optional string or null`

    The `id` (`msg_...`) from this client's previous /v1/messages response. The server compares that request's prompt fingerprint against this one and returns `diagnostics.cache_miss_reason` when the prompt-cache prefix could not be reused. Pass `null` on the first turn to opt in without a prior message to compare.

    maxLength: 256

- `fallback_credit_token: optional string or BetaFallbackCreditTokenParam or null`

  The `fallback_credit_token` from a prior refusal's `stop_details`.

  When a preceding request was refused and returned a `fallback_credit_token`,
  pass that code here on the retry to have the retry's cache-creation tokens
  for the prefix that was warm on the refused model billed at the cache-read
  rate. Must be redeemed by the same organization and workspace, with the same
  request body (optionally extended by one appended `assistant` message whose
  content is the partial text — with any trailing whitespace stripped from
  the final text block — and paired server-tool blocks streamed before the
  refusal; the appended-assistant form is not available for requests with
  `output_format` set or forced `tool_choice`), on an eligible fallback
  model, on the same platform,
  and within 5 minutes of the refusal; a mismatch is a 400. A token minted
  mid-server-tool-loop whose partial content was continuable may only be
  redeemed with the appended-assistant form — if an exact-body retry is
  rejected with a 400 saying the token must be redeemed by continuing the
  partial response, retry with the appended-assistant form instead.

  When the appended-assistant form is used on a model that otherwise disallows
  assistant-turn prefill, this token also authorizes that one prefill.

  - `string`

  - `BetaFallbackCreditTokenParam object`

    Object form of `fallback_credit_token`: the token plus a redemption
    mode.

    Requires `anthropic-beta: fallback-credit-2026-07-01`; without that
    header the field accepts the bare string only. The bare string and the
    mode-less object are equivalent (both select `strict`), so wrapping
    an existing token changes nothing by itself.

    - `token: string`

      The opaque `fallback_credit_token` from a prior refusal's `stop_details` — the same string the bare-string form carries.

      minLength: 1, maxLength: 2048

    - `mode: optional "strict" or "best_effort"`

      How a failing token affects the retry. `strict` (the default, and the bare-string behavior): a failing redemption is a 400 and the retry is not served. `best_effort`: the retry is served either way — a token-layer failure no longer rejects the request; the retry proceeds at normal price and the outcome is reported on the response's `usage.fallback_credit`. Two failures stay hard in both modes: a malformed token, and combining `fallback_credit_token` with `fallbacks`.

      - `"strict"`

      - `"best_effort"`

- `fallbacks: optional BetaFallbacksParam or null`

  Opt-in server-side retry on one or more substitute models when the requested model declines for policy reasons. Tried in order: if the first entry also declines, the second is tried, and so on. Some models don't support fallbacks; on those models, a list of fallback models returns a 400 error. See [Server-side fallback](https://platform.claude.com/docs/en/build-with-claude/refusals-and-fallback?sdk=http#server-side-fallback). The string "default" requests the requested model's server-defined default fallback configuration. On a model that doesn't support fallbacks, the request runs on the requested model alone, so a declined request stays declined.

  - `array of BetaFallbackParam`

    - `model: Model`

      The model that will complete your prompt.

      See [models](https://docs.anthropic.com/en/docs/models-overview) for additional details and options.

    - `max_tokens: optional number or null`

      The `max_tokens` for the fallback attempt that uses this `fallbacks` entry's `model`, in place of the request's `max_tokens`. If you leave it out or set it to `null`, the attempt uses the request's `max_tokens`.

      See the [refusals and fallback guide](https://platform.claude.com/docs/en/build-with-claude/refusals-and-fallback?sdk=http#naming-your-own-fallback-models) to learn more about fallback entries.

    - `output_config: optional BetaOutputConfig or null`

      Output parameters for the fallback attempt that uses this `fallbacks` entry's `model`, combined with the request's `output_config` one field at a time.

      - `format`: If you leave it out, the attempt uses the request's `format`. If you set it to `null`, the attempt runs without a format.
      - `effort`: If you leave it out, the attempt uses the request's `effort` when `model` supports that level with the attempt's `thinking`. If the request doesn't set `effort`, if `model` doesn't support the level, or if you set `effort` to `null`, the attempt runs at the default effort of `model`.
      - `task_budget`: If you leave it out, the attempt uses the request's `task_budget` when `model` accepts a task budget of that size. If the request doesn't set `task_budget`, if `model` doesn't accept it, or if you set `task_budget` to `null`, the attempt runs without a task budget.

      Set `output_config` to `null` to run the attempt without a format or a task budget, at the default effort of `model`.

      These rules apply with the `server-side-fallback-2026-07-01` beta header.

      - `effort: optional "low" or "medium" or "high" or 2 more or null`

        How much effort the model should put into its response. Higher effort levels may result in more thorough analysis but take longer.

        Valid values are `low`, `medium`, `high`, `xhigh`, or `max`.

        - `"low"`

        - `"medium"`

        - `"high"`

        - `"xhigh"`

        - `"max"`

      - `format: optional BetaJSONOutputFormat or null`

        A schema to specify Claude's output format in responses. See [structured outputs](https://platform.claude.com/docs/en/build-with-claude/structured-outputs?sdk=http)

        - `type: "json_schema"`

        - `schema: map[unknown]`

          The JSON schema of the format

      - `task_budget: optional BetaTokenTaskBudget or null`

        Configuration for token budget tracking across contexts.

        - `type: "tokens"`

          The budget type. Currently only 'tokens' is supported.

        - `total: number`

          Total token budget across all contexts in the session.

          minimum: 1024

        - `remaining: optional number or null`

          Remaining tokens in the budget. Use this to track usage across contexts when implementing compaction client-side. Defaults to total if not provided.

          minimum: 0

    - `speed: optional "standard" or "fast" or null`

      The inference speed mode for the fallback attempt that uses this `fallbacks` entry's `model`. If you leave it out, the attempt runs at `fast` speed only when the request sets `speed` to `fast` and your organization can use fast mode on `model`.

      Otherwise, or when you set this field to `null`, the attempt runs at `standard` speed.

      These rules apply with the `server-side-fallback-2026-07-01` beta header.

      - `"standard"`

      - `"fast"`

    - `thinking: optional BetaThinkingConfigEnabled or BetaThinkingConfigDisabled or BetaThinkingConfigBetweenTools or BetaThinkingConfigAdaptive or null`

      The thinking configuration for the fallback attempt that uses this `fallbacks` entry's `model`. If you leave it out, the attempt uses the request's `thinking` when `model` supports that thinking `type`.

      If you leave it out and the request's thinking `type` is `between_tools` but `model` doesn't support `between_tools`, the attempt uses `disabled` if `model` supports it. Otherwise, if `model` doesn't support the request's thinking `type`, if the request doesn't set `thinking`, or if you set this field to `null`, the attempt uses the thinking `type` that `model` uses when a request leaves out `thinking`. The request's `thinking.display` still applies where `model` allows it.

      These rules apply with the `server-side-fallback-2026-07-01` beta header.

      - `BetaThinkingConfigEnabled object`

        - `type: "enabled"`

        - `budget_tokens: number`

          Determines how many tokens Claude can use for its internal reasoning process. Larger budgets can enable more thorough analysis for complex problems, improving response quality.

          Must be ≥1024 and less than `max_tokens`.

          See [extended thinking](https://platform.claude.com/docs/en/build-with-claude/extended-thinking?sdk=http) for details.

          minimum: 1024

        - `block_binding: optional BetaThinkingBlockBinding or null`

          Controls for block binding: what happens when a thinking block this request sends back fails the conversation check. `null`, absent or an empty object means every default.

          - `prefix_mismatch_behavior: optional BetaThinkingPrefixMismatchBehavior or null`

            "error" (default) | "drop_block". What happens when a thinking block in `messages` fails the conversation check (it was created in a different conversation, or the messages before it have changed since). "error" fails the request with a 400 error. "drop_block" removes the failing blocks and the request proceeds; each removal is reported in `input_transformations`.

            - `"error"`

            - `"drop_block"`

        - `display: optional "summarized" or "omitted" or "updates" or "titles" or null`

          Controls how thinking content appears in the response. When set to `summarized`, thinking is returned normally. When set to `omitted`, thinking content is redacted but a signature is returned for multi-turn continuity. The default depends on the model; see [Controlling thinking display](https://platform.claude.com/docs/en/build-with-claude/thinking?sdk=http#controlling-thinking-display).

          - `"summarized"`

          - `"omitted"`

          - `"updates"`

          - `"titles"`

      - `BetaThinkingConfigDisabled object`

        - `type: "disabled"`

      - `BetaThinkingConfigBetweenTools object`

        - `type: "between_tools"`

      - `BetaThinkingConfigAdaptive object`

        - `type: "adaptive"`

        - `block_binding: optional BetaThinkingBlockBinding or null`

          Controls for block binding: what happens when a thinking block this request sends back fails the conversation check. `null`, absent or an empty object means every default.

        - `display: optional "summarized" or "omitted" or "updates" or "titles" or null`

          Controls how thinking content appears in the response. When set to `summarized`, thinking is returned normally. When set to `omitted`, thinking content is redacted but a signature is returned for multi-turn continuity. The default depends on the model; see [Controlling thinking display](https://platform.claude.com/docs/en/build-with-claude/thinking?sdk=http#controlling-thinking-display).

          - `"summarized"`

          - `"omitted"`

          - `"updates"`

          - `"titles"`

  - `"default"`

- `inference_geo: optional string or null`

  Specifies the geographic region for inference processing. If not specified, the workspace's `default_inference_geo` is used.

- `mcp_servers: optional array of BetaRequestMCPServerURLDefinition`

  MCP servers to be utilized in this request

  maxItems: 20

  - `type: "url"`

  - `name: string`

  - `url: string`

  - `authorization_token: optional string or null`

  - `tool_configuration: optional BetaRequestMCPServerToolConfiguration or null`

    - `allowed_tools: optional array of string or null`

    - `enabled: optional boolean or null`

- `metadata: optional BetaMetadata`

  An object describing metadata about the request.

  - `user_id: optional string or null`

    An external identifier for the user who is associated with the request.

    This should be a uuid, hash value, or other opaque identifier. Anthropic may use this id to help detect abuse. Do not include any identifying information such as name, email address, or phone number.

    maxLength: 512

- `output_config: optional BetaOutputConfig`

  Configuration options for the model's output, such as the output format.

- `resumption: optional BetaResumptionParam or null`

  With `{"type": "enabled"}`, a response that stops at `max_tokens`, the server timeout, `pause_turn` or a refusal leaves any incomplete block out of `content`, and `stop_details.resumption` says whether a token continues the turn. After a refusal, the token is for another model. `{"type": "disabled"}`, the default, returns no token.

  - `BetaResumptionEnabled object`

    Pause the turn at a limit.

    - `type: "enabled"`

    - `token: optional string or null`

      The token in `stop_details.resumption` of the response that this request continues.

  - `BetaResumptionDisabled object`

    End the response at a limit.

    - `type: "disabled"`

- `server_timeout_minutes: optional number or null`

  How many minutes the server works on the request: an integer from 15 to 60. The default is 60. The value is an upper bound and is not precise. A request that is still running at the timeout ends in a `timeout_error`. With `resumption` enabled, it ends with `stop_reason: "server_timeout"` instead, unless it has no new output or the server cannot stop it cleanly. A client that enables `resumption` can set its own timeout to the same value.

  minimum: 15, maximum: 60

- `service_tier: optional "auto" or "standard_only"`

  Determines whether to use priority capacity (if available) or standard capacity for this request.

  Anthropic offers different levels of service for your API requests. See [service-tiers](https://platform.claude.com/docs/en/api/service-tiers?sdk=http) for details.

  - `"auto"`

  - `"standard_only"`

- `speed: optional "standard" or "fast" or null`

  The inference speed mode for this request. `"fast"` enables high output-tokens-per-second inference.

  Some models require the `fast-mode-2026-02-01` beta header when `speed` is `"fast"`. See [fast mode](https://platform.claude.com/docs/en/build-with-claude/fast-mode?sdk=http) for which models.

  - `"standard"`

  - `"fast"`

- `stop_sequences: optional array of string`

  Custom text sequences that will cause the model to stop generating.

  Our models will normally stop when they have naturally completed their turn, which will result in a response `stop_reason` of `"end_turn"`.

  If you want the model to stop generating when it encounters custom strings of text, you can use the `stop_sequences` parameter. If the model encounters one of the custom sequences, the response `stop_reason` value will be `"stop_sequence"` and the response `stop_sequence` value will contain the matched stop sequence.

- `stream: optional boolean`

  Whether to incrementally stream the response using server-sent events. When `true`, SDKs return a raw event stream.

  In the TypeScript, Python and Ruby SDKs, the recommended way to stream is `messages.stream()`. It sets `stream` for you and accumulates the events into the final message. See [Streaming with SDKs](https://platform.claude.com/docs/en/build-with-claude/streaming?sdk=http#streaming-with-sdks) for an example in each language.

- `system: optional string or array of BetaTextBlockParam`

  System prompt.

  A system prompt is a way of providing context and instructions to Claude, such as specifying a particular goal or role. See our [guide to system prompts](https://platform.claude.com/docs/en/build-with-claude/prompt-engineering/claude-prompting-best-practices?sdk=http#give-claude-a-role).

  - `string`

  - `array of BetaTextBlockParam`

    - `type: "text"`

    - `text: string`

      minLength: 1

    - `cache_control: optional BetaCacheControlEphemeral or null`

      Create a cache control breakpoint at this content block.

    - `citations: optional array of BetaTextCitationParam or null`

- `thinking: optional BetaThinkingConfigParam`

  Configuration for Claude's thinking.

  With `{"type": "adaptive"}`, Claude decides when and how much to think. With `{"type": "enabled"}` (manual extended thinking), you set a `budget_tokens` of at least 1,024. Thinking tokens count toward your `max_tokens` limit.

  Which `type` values are accepted, and what happens when you omit `thinking`, depend on the model. See [thinking](https://platform.claude.com/docs/en/build-with-claude/thinking?sdk=http#configuring-thinking) for each model's behavior.

  - `BetaThinkingConfigEnabled object`

  - `BetaThinkingConfigDisabled object`

  - `BetaThinkingConfigBetweenTools object`

  - `BetaThinkingConfigAdaptive object`

- `thread: optional BetaMessageThreadParam or null`

  Server-held conversation state (a Thread). `{"type": "create"}` asks the server to hold this conversation's state under the response's `id`; `{"type": "continue", "previous_message_id": ...}` resumes from a previous response so only the new turn's messages are sent. The response shape is unchanged.

  - `BetaThreadCreateParams object`

    Start holding conversation state under this response's `id`.

    - `type: "create"`

  - `BetaThreadContinueParams object`

    Resume from the response named by `previous_message_id`.

    - `type: "continue"`

    - `previous_message_id: string`

      The `id` of the previous response in this Thread.

- `tool_choice: optional BetaToolChoice`

  How the model should use the provided tools. The model can use a specific tool, any available tool, decide by itself, or not use tools at all.

  - `BetaToolChoiceAuto object`

    The model will automatically decide whether to use tools.

    - `type: "auto"`

    - `disable_parallel_tool_use: optional boolean`

      Whether to disable parallel tool use.

      Defaults to `false`. If set to `true`, the model will output at most one tool use.

  - `BetaToolChoiceAny object`

    The model will use any available tools.

    - `type: "any"`

    - `disable_parallel_tool_use: optional boolean`

      Whether to disable parallel tool use.

      Defaults to `false`. If set to `true`, the model will output exactly one tool use.

  - `BetaToolChoiceTool object`

    The model will use the specified tool with `tool_choice.name`.

    - `type: "tool"`

    - `name: string`

      The name of the tool to use.

    - `disable_parallel_tool_use: optional boolean`

      Whether to disable parallel tool use.

      Defaults to `false`. If set to `true`, the model will output exactly one tool use.

  - `BetaToolChoiceNone object`

    The model will not be allowed to use tools.

    - `type: "none"`

- `tools: optional array of BetaToolUnion`

  Definitions of tools that the model may use.

  If you include `tools` in your API request, the model may return `tool_use` content blocks that represent the model's use of those tools. You can then run those tools using the tool input generated by the model and then optionally return results back to the model using `tool_result` content blocks.

  There are two types of tools: **client tools** and **server tools**. The behavior described below applies to client tools. For [server tools](https://platform.claude.com/docs/en/agents-and-tools/tool-use/server-tools?sdk=http), see their individual documentation as each has its own behavior (e.g., the [web search tool](https://platform.claude.com/docs/en/agents-and-tools/tool-use/web-search-tool?sdk=http)).

  Each tool definition includes:

  * `name`: Name of the tool.
  * `description`: Optional, but strongly-recommended description of the tool.
  * `input_schema`: [JSON schema](https://json-schema.org/draft/2020-12) for the tool `input` shape that the model will produce in `tool_use` output content blocks.

  For example, if you defined `tools` as:

  ```json
  [
    {
      "name": "get_stock_price",
      "description": "Get the current stock price for a given ticker symbol.",
      "input_schema": {
        "type": "object",
        "properties": {
          "ticker": {
            "type": "string",
            "description": "The stock ticker symbol, e.g. AAPL for Apple Inc."
          }
        },
        "required": ["ticker"]
      }
    }
  ]
  ```

  And then asked the model "What's the S&P 500 at today?", the model might produce `tool_use` content blocks in the response like this:

  ```json
  [
    {
      "type": "tool_use",
      "id": "toolu_01D7FLrfh4GYq7yT1ULFeyMV",
      "name": "get_stock_price",
      "input": { "ticker": "^GSPC" }
    }
  ]
  ```

  You might then run your `get_stock_price` tool with `{"ticker": "^GSPC"}` as an input, and return the following back to the model in a subsequent `user` message:

  ```json
  [
    {
      "type": "tool_result",
      "tool_use_id": "toolu_01D7FLrfh4GYq7yT1ULFeyMV",
      "content": "259.75 USD"
    }
  ]
  ```

  Tools can be used for workflows that include running client-side tools and functions, or more generally whenever you want the model to produce a particular JSON structure of output.

  See our [guide](https://platform.claude.com/docs/en/agents-and-tools/tool-use/overview?sdk=http) for more details.

  - `BetaTool object`

  - `BetaToolBash20241022 object`

  - `BetaToolBash20250124 object`

  - `BetaCodeExecutionTool20250522 object`

  - `BetaCodeExecutionTool20250825 object`

  - `BetaCodeExecutionTool20260120 object`

    A `tools` entry for the code execution tool, version `code_execution_20260120`. It adds REPL state persistence to version `code_execution_20250825`.

    REPL state persistence applies with programmatic tool calling. With it, the Python interpreter state, such as variable bindings, persists across requests that reuse the container.

    See the [code execution tool guide](https://platform.claude.com/docs/en/agents-and-tools/tool-use/code-execution-tool?sdk=http#tool-versions) to learn what each tool version adds.

  - `BetaCodeExecutionTool20260521 object`

    Code execution tool with REPL state persistence.

  - `BetaBrowserToolset20260801 object`

    The browser toolset: a single `tools[]` entry (carrying no
    `name`) that declares the browser tool family. The model is served
    the family's tool with any members disabled via `configs` removed
    from its schema.

  - `BetaToolComputerUse20241022 object`

  - `BetaMemoryTool20250818 object`

  - `BetaToolComputerUse20250124 object`

  - `BetaToolTextEditor20241022 object`

  - `BetaToolComputerUse20251124 object`

  - `BetaComputerToolset20260801 object`

    The computer toolset: a single `tools[]` entry (carrying no
    `name`) that declares the computer tool family. The model is
    served the family's tool with any members disabled via `configs`
    removed from its schema. Every member is enabled by default, zoom
    included. The single-tool options `display_number` and
    `enable_zoom` are not fields of a toolset entry — it carries only
    `type`, `configs`, and `cache_control`; zoom is controlled
    via `configs.zoom.enabled`.

  - `BetaToolTextEditor20250124 object`

  - `BetaToolTextEditor20250429 object`

  - `BetaToolTextEditor20250728 object`

  - `BetaWebSearchTool20250305 object`

  - `BetaWebFetchTool20250910 object`

  - `BetaWebSearchTool20260209 object`

  - `BetaWebFetchTool20260209 object`

  - `BetaWebFetchTool20260309 object`

    Web fetch tool with use_cache parameter for bypassing cached content.

  - `BetaWebSearchTool20260318 object`

  - `BetaWebFetchTool20260318 object`

  - `BetaAdvisorTool20260301 object`

  - `BetaToolSearchToolBM25_20251119 object`

  - `BetaToolSearchToolRegex20251119 object`

  - `BetaMCPToolset object`

    Configuration for a group of tools from an MCP server.

    Allows configuring enabled status and defer_loading for all tools
    from an MCP server, with optional per-tool overrides.

  - `BetaWaitTool20261101 object`

    The tool that the model calls when it has nothing to do until a running
    tool call has a result.

    Declare it from the first request of a conversation, so that `tools` does not
    change midway. A request must declare it once `messages` holds a `tool_result`
    whose `status` is `running`, or a later result for the same call.

    The API does not wait. After a `wait` call, send your next request when a
    result is ready, or when any `timeout_seconds` in the `wait` call's input or
    your `max_wait_seconds` has passed. In that request, answer the `wait` call
    with a `tool_result` of its own, and send each ready result as a `tool_result`
    with the `tool_use_id` of the call that it belongs to.

- `output_format: optional BetaJSONOutputFormat or null`

  **Deprecated**: Use `output_config.format` instead. This parameter will be removed in a future release.

  A schema to specify Claude's output format in responses. `output_config.format` replaces this parameter. See [structured outputs](https://platform.claude.com/docs/en/build-with-claude/structured-outputs?sdk=http)

### Returns

- `BetaMessage object`

  - `type: "message"`

    Object type.

    For Messages, this is always `"message"`.

    default: message

  - `id: string`

    Unique object identifier.

    The format and length of IDs may change over time.

  - `container: BetaContainer or null`

    Information about the container used in this request.

    This will be non-null if a container tool (e.g. code execution) was used.

    - `id: string`

      Identifier for the container used in this request

    - `expires_at: string`

      The time at which the container will expire.

      format: date-time

    - `skills: array of BetaContainerSkill or null`

      Skills loaded in the container

      - `type: "anthropic" or "custom"`

        Type of skill - either 'anthropic' (built-in) or 'custom' (user-defined)

        - `"anthropic"`

        - `"custom"`

      - `skill_id: string`

        Skill ID

        minLength: 1, maxLength: 64

      - `version: string`

        The resolved version: a skill version ID for custom skills.

        minLength: 1, maxLength: 64

  - `content: array of BetaContentBlock`

    Content generated by the model.

    This is an array of content blocks, each of which has a `type` that determines its shape.

    Example:

    ```json
    [{"type": "text", "text": "Hi, I'm Claude."}]
    ```

    If the request input `messages` ended with an `assistant` turn, then the response `content` will continue directly from that last turn. You can use this to constrain the model's output.

    For example, if the input `messages` were:

    ```json
    [
      {"role": "user", "content": "What's the Greek name for Sun? (A) Sol (B) Helios (C) Sun"},
      {"role": "assistant", "content": "The best answer is ("}
    ]
    ```

    Then the response `content` might be:

    ```json
    [{"type": "text", "text": "B)"}]
    ```

    - `BetaTextBlock object`

      - `type: "text"`

        default: text

      - `citations: array of BetaTextCitation or null`

        Citations supporting the text block.

        The type of citation returned will depend on the type of document being cited. Citing a PDF results in `page_location`, plain text results in `char_location`, and content document results in `content_block_location`.

        - `BetaCitationCharLocation object`

          - `type: "char_location"`

            default: char_location

          - `cited_text: string`

          - `document_index: number`

            minimum: 0

          - `document_title: string or null`

          - `end_char_index: number`

          - `file_id: string or null`

          - `start_char_index: number`

            minimum: 0

        - `BetaCitationPageLocation object`

          - `type: "page_location"`

            default: page_location

          - `cited_text: string`

          - `document_index: number`

            minimum: 0

          - `document_title: string or null`

          - `end_page_number: number`

          - `file_id: string or null`

          - `start_page_number: number`

            minimum: 1

        - `BetaCitationContentBlockLocation object`

          - `type: "content_block_location"`

            default: content_block_location

          - `cited_text: string`

            The full text of the cited block range, concatenated.

            Always equals the contents of `content[start_block_index:end_block_index]` joined together. The text block is the minimal citable unit; this field is never a substring of a single block. Not counted toward output tokens, and not counted toward input tokens when sent back in subsequent turns.

          - `document_index: number`

            minimum: 0

          - `document_title: string or null`

          - `end_block_index: number`

            Exclusive 0-based end index of the cited block range in the source's `content` array.

            Always greater than `start_block_index`; a single-block citation has `end_block_index = start_block_index + 1`.

          - `file_id: string or null`

          - `start_block_index: number`

            0-based index of the first cited block in the source's `content` array.

            minimum: 0

        - `BetaCitationsWebSearchResultLocation object`

          - `type: "web_search_result_location"`

            default: web_search_result_location

          - `cited_text: string`

          - `encrypted_index: string`

          - `title: string or null`

            maxLength: 512

          - `url: string`

        - `BetaCitationSearchResultLocation object`

          - `type: "search_result_location"`

            default: search_result_location

          - `cited_text: string`

            The full text of the cited block range, concatenated.

            Always equals the contents of `content[start_block_index:end_block_index]` joined together. The text block is the minimal citable unit; this field is never a substring of a single block. Not counted toward output tokens, and not counted toward input tokens when sent back in subsequent turns.

          - `end_block_index: number`

            Exclusive 0-based end index of the cited block range in the source's `content` array.

            Always greater than `start_block_index`; a single-block citation has `end_block_index = start_block_index + 1`.

          - `search_result_index: number`

            0-based index of the cited search result among all `search_result` content blocks in the request, in the order they appear across messages and tool results.

            Counted separately from `document_index`; server-side web search results are not included in this count.

            minimum: 0

          - `source: string`

          - `start_block_index: number`

            0-based index of the first cited block in the source's `content` array.

            minimum: 0

          - `title: string or null`

      - `text: string`

    - `BetaThinkingBlock object`

      - `type: "thinking"`

        default: thinking

      - `signature: string`

        A value used to verify that this thinking block was generated by Claude when it is passed back to the API.

        This is an opaque field and should not be interpreted or parsed. When passing thinking blocks back to the API (required when using tools with extended thinking), pass them back exactly as received, with this field intact.

        See [extended thinking](https://platform.claude.com/docs/en/build-with-claude/extended-thinking?sdk=http) for details.

      - `thinking: string`

        The text of Claude's thinking process for this block.

    - `BetaRedactedThinkingBlock object`

      - `type: "redacted_thinking"`

        default: redacted_thinking

      - `data: string`

        The contents of this redacted thinking block, returned when portions of the model's thinking were safety-redacted. This field is opaque and encrypted, with no readable content.

        Pass `redacted_thinking` blocks back to the API unchanged when continuing a multi-turn conversation.

        See [extended thinking](https://platform.claude.com/docs/en/build-with-claude/extended-thinking?sdk=http#redacted-thinking-blocks) for details.

    - `BetaToolUseBlock object`

      - `type: "tool_use"`

        default: tool_use

      - `id: string`

        pattern: ^[a-zA-Z0-9_-]+$

      - `input: map[unknown]`

      - `name: string`

        minLength: 1

      - `caller: optional BetaDirectCaller or BetaServerToolCaller or BetaServerToolCaller20260120`

        - `BetaDirectCaller object`

          Tool invocation directly from the model.

          - `type: "direct"`

        - `BetaServerToolCaller object`

          Tool invocation generated by a server-side tool.

          - `type: "code_execution_20250825"`

          - `tool_id: string`

            pattern: ^srvtoolu_[a-zA-Z0-9_]+$

        - `BetaServerToolCaller20260120 object`

          - `type: "code_execution_20260120"`

          - `tool_id: string`

            pattern: ^srvtoolu_[a-zA-Z0-9_]+$

      - `toolset_name: optional string or null`

        For a toolset member tool_use, the toolset family.

        minLength: 1, maxLength: 64, pattern: ^[a-zA-Z0-9_-]+$

    - `BetaServerToolUseBlock object`

      - `type: "server_tool_use"`

        default: server_tool_use

      - `id: string`

        pattern: ^srvtoolu_[a-zA-Z0-9_]+$

      - `input: map[unknown]`

      - `name: "advisor" or "web_search" or "web_fetch" or 5 more`

        - `"advisor"`

        - `"web_search"`

        - `"web_fetch"`

        - `"code_execution"`

        - `"bash_code_execution"`

        - `"text_editor_code_execution"`

        - `"tool_search_tool_regex"`

        - `"tool_search_tool_bm25"`

      - `caller: optional BetaDirectCaller or BetaServerToolCaller or BetaServerToolCaller20260120`

        - `BetaDirectCaller object`

          Tool invocation directly from the model.

        - `BetaServerToolCaller object`

          Tool invocation generated by a server-side tool.

        - `BetaServerToolCaller20260120 object`

    - `BetaWebSearchToolResultBlock object`

      - `type: "web_search_tool_result"`

        default: web_search_tool_result

      - `content: BetaWebSearchToolResultBlockContent`

        - `BetaWebSearchToolResultErrorObject object`

          - `type: "web_search_tool_result_error"`

            default: web_search_tool_result_error

          - `error_code: BetaWebSearchToolResultErrorCode`

            - `"invalid_tool_input"`

            - `"unavailable"`

            - `"max_uses_exceeded"`

            - `"too_many_requests"`

            - `"query_too_long"`

            - `"request_too_large"`

        - `array of BetaWebSearchResultBlock`

          - `type: "web_search_result"`

            default: web_search_result

          - `encrypted_content: string`

          - `page_age: string or null`

          - `title: string`

          - `url: string`

      - `tool_use_id: string`

        pattern: ^srvtoolu_[a-zA-Z0-9_]+$

      - `caller: optional BetaDirectCaller or BetaServerToolCaller or BetaServerToolCaller20260120`

        - `BetaDirectCaller object`

          Tool invocation directly from the model.

        - `BetaServerToolCaller object`

          Tool invocation generated by a server-side tool.

        - `BetaServerToolCaller20260120 object`

    - `BetaWebFetchToolResultBlock object`

      - `type: "web_fetch_tool_result"`

        default: web_fetch_tool_result

      - `content: BetaWebFetchToolResultErrorBlock or BetaWebFetchBlock`

        - `BetaWebFetchToolResultErrorBlock object`

          - `type: "web_fetch_tool_result_error"`

            default: web_fetch_tool_result_error

          - `error_code: BetaWebFetchToolResultErrorCode`

            - `"invalid_tool_input"`

            - `"url_too_long"`

            - `"url_not_allowed"`

            - `"url_not_in_prior_context"`

            - `"url_not_accessible"`

            - `"unsupported_content_type"`

            - `"too_many_requests"`

            - `"max_uses_exceeded"`

            - `"unavailable"`

            - `"content_too_large"`

        - `BetaWebFetchBlock object`

          - `type: "web_fetch_result"`

            default: web_fetch_result

          - `content: BetaDocumentBlock`

            - `type: "document"`

              default: document

            - `citations: BetaCitationConfig or null`

              Citation configuration for the document

              - `enabled: boolean`

                default: false

            - `source: BetaBase64PDFSource or BetaPlainTextSource`

              - `BetaBase64PDFSource object`

                - `type: "base64"`

                - `data: string`

                  format: byte

                - `media_type: "application/pdf"`

              - `BetaPlainTextSource object`

                - `type: "text"`

                - `data: string`

                - `media_type: "text/plain"`

            - `title: string or null`

              The title of the document

          - `retrieved_at: string or null`

            ISO 8601 timestamp when the content was retrieved

          - `url: string`

            Fetched content URL

      - `tool_use_id: string`

        pattern: ^srvtoolu_[a-zA-Z0-9_]+$

      - `caller: optional BetaDirectCaller or BetaServerToolCaller or BetaServerToolCaller20260120`

        - `BetaDirectCaller object`

          Tool invocation directly from the model.

        - `BetaServerToolCaller object`

          Tool invocation generated by a server-side tool.

        - `BetaServerToolCaller20260120 object`

    - `BetaAdvisorToolResultBlock object`

      - `type: "advisor_tool_result"`

        default: advisor_tool_result

      - `content: BetaAdvisorToolResultErrorObject or BetaAdvisorResultBlock or BetaAdvisorRedactedResultBlock`

        - `BetaAdvisorToolResultErrorObject object`

          - `type: "advisor_tool_result_error"`

            default: advisor_tool_result_error

          - `error_code: "max_uses_exceeded" or "prompt_too_long" or "too_many_requests" or 4 more`

            - `"max_uses_exceeded"`

            - `"prompt_too_long"`

            - `"too_many_requests"`

            - `"overloaded"`

            - `"unavailable"`

            - `"execution_time_exceeded"`

            - `"model_not_found"`

        - `BetaAdvisorResultBlock object`

          - `type: "advisor_result"`

            default: advisor_result

          - `stop_reason: string or null`

            The advisor sub-inference's stop reason (same values as the top-level message `stop_reason`). `max_tokens` indicates the advisor's output was truncated at the tool's `max_tokens` value or the advisor model's policy cap.

          - `text: string`

        - `BetaAdvisorRedactedResultBlock object`

          - `type: "advisor_redacted_result"`

            default: advisor_redacted_result

          - `encrypted_content: string`

            Opaque blob containing the advisor's output. Round-trip verbatim; do not inspect or modify.

          - `stop_reason: string or null`

            The advisor sub-inference's stop reason (same values as the top-level message `stop_reason`).

      - `tool_use_id: string`

        pattern: ^srvtoolu_[a-zA-Z0-9_]+$

    - `BetaCodeExecutionToolResultBlock object`

      - `type: "code_execution_tool_result"`

        default: code_execution_tool_result

      - `content: BetaCodeExecutionToolResultBlockContent`

        - `BetaCodeExecutionToolResultErrorObject object`

          - `type: "code_execution_tool_result_error"`

            default: code_execution_tool_result_error

          - `error_code: BetaCodeExecutionToolResultErrorCode`

            - `"invalid_tool_input"`

            - `"unavailable"`

            - `"too_many_requests"`

            - `"execution_time_exceeded"`

        - `BetaCodeExecutionResultBlock object`

          - `type: "code_execution_result"`

            default: code_execution_result

          - `content: array of BetaCodeExecutionOutputBlock`

            - `type: "code_execution_output"`

              default: code_execution_output

            - `file_id: string`

          - `return_code: number`

          - `stderr: string`

          - `stdout: string`

        - `BetaEncryptedCodeExecutionResultBlock object`

          The output and exit code of Python code that Claude ran with the code execution tool, with standard output in encrypted form.

          The API returns this block in place of `code_execution_result` when the code called the web search tool.

          See the [programmatic tool calling guide](https://platform.claude.com/docs/en/agents-and-tools/tool-use/programmatic-tool-calling?sdk=http) to learn more about programmatic tool calling.

          - `type: "encrypted_code_execution_result"`

            default: encrypted_code_execution_result

          - `content: array of BetaCodeExecutionOutputBlock`

            - `type: "code_execution_output"`

              default: code_execution_output

            - `file_id: string`

          - `encrypted_stdout: string`

          - `return_code: number`

          - `stderr: string`

      - `tool_use_id: string`

        pattern: ^srvtoolu_[a-zA-Z0-9_]+$

    - `BetaBashCodeExecutionToolResultBlock object`

      - `type: "bash_code_execution_tool_result"`

        default: bash_code_execution_tool_result

      - `content: BetaBashCodeExecutionToolResultErrorObject or BetaBashCodeExecutionResultBlock`

        - `BetaBashCodeExecutionToolResultErrorObject object`

          - `type: "bash_code_execution_tool_result_error"`

            default: bash_code_execution_tool_result_error

          - `error_code: "invalid_tool_input" or "unavailable" or "too_many_requests" or 2 more`

            - `"invalid_tool_input"`

            - `"unavailable"`

            - `"too_many_requests"`

            - `"execution_time_exceeded"`

            - `"output_file_too_large"`

        - `BetaBashCodeExecutionResultBlock object`

          - `type: "bash_code_execution_result"`

            default: bash_code_execution_result

          - `content: array of BetaBashCodeExecutionOutputBlock`

            - `type: "bash_code_execution_output"`

              default: bash_code_execution_output

            - `file_id: string`

          - `return_code: number`

          - `stderr: string`

          - `stdout: string`

      - `tool_use_id: string`

        pattern: ^srvtoolu_[a-zA-Z0-9_]+$

    - `BetaTextEditorCodeExecutionToolResultBlock object`

      - `type: "text_editor_code_execution_tool_result"`

        default: text_editor_code_execution_tool_result

      - `content: BetaTextEditorCodeExecutionToolResultErrorObject or BetaTextEditorCodeExecutionViewResultBlock or BetaTextEditorCodeExecutionCreateResultBlock or BetaTextEditorCodeExecutionStrReplaceResultBlock`

        - `BetaTextEditorCodeExecutionToolResultErrorObject object`

          - `type: "text_editor_code_execution_tool_result_error"`

            default: text_editor_code_execution_tool_result_error

          - `error_code: "invalid_tool_input" or "unavailable" or "too_many_requests" or 2 more`

            - `"invalid_tool_input"`

            - `"unavailable"`

            - `"too_many_requests"`

            - `"execution_time_exceeded"`

            - `"file_not_found"`

          - `error_message: string or null`

        - `BetaTextEditorCodeExecutionViewResultBlock object`

          - `type: "text_editor_code_execution_view_result"`

            default: text_editor_code_execution_view_result

          - `content: string`

          - `file_type: "text" or "image" or "pdf"`

            - `"text"`

            - `"image"`

            - `"pdf"`

          - `num_lines: number or null`

          - `start_line: number or null`

          - `total_lines: number or null`

        - `BetaTextEditorCodeExecutionCreateResultBlock object`

          - `type: "text_editor_code_execution_create_result"`

            default: text_editor_code_execution_create_result

          - `is_file_update: boolean`

        - `BetaTextEditorCodeExecutionStrReplaceResultBlock object`

          - `type: "text_editor_code_execution_str_replace_result"`

            default: text_editor_code_execution_str_replace_result

          - `lines: array of string or null`

          - `new_lines: number or null`

          - `new_start: number or null`

          - `old_lines: number or null`

          - `old_start: number or null`

      - `tool_use_id: string`

        pattern: ^srvtoolu_[a-zA-Z0-9_]+$

    - `BetaToolSearchToolResultBlock object`

      - `type: "tool_search_tool_result"`

        default: tool_search_tool_result

      - `content: BetaToolSearchToolResultErrorObject or BetaToolSearchToolSearchResultBlock`

        - `BetaToolSearchToolResultErrorObject object`

          - `type: "tool_search_tool_result_error"`

            default: tool_search_tool_result_error

          - `error_code: "invalid_tool_input" or "unavailable" or "too_many_requests" or "execution_time_exceeded"`

            - `"invalid_tool_input"`

            - `"unavailable"`

            - `"too_many_requests"`

            - `"execution_time_exceeded"`

          - `error_message: string or null`

        - `BetaToolSearchToolSearchResultBlock object`

          - `type: "tool_search_tool_search_result"`

            default: tool_search_tool_search_result

          - `tool_references: array of BetaToolReferenceBlock`

            - `type: "tool_reference"`

              default: tool_reference

            - `tool_name: string`

              minLength: 1, maxLength: 256, pattern: ^[a-zA-Z0-9_-]{1,256}$

      - `tool_use_id: string`

        pattern: ^srvtoolu_[a-zA-Z0-9_]+$

    - `BetaMCPToolUseBlock object`

      - `type: "mcp_tool_use"`

        default: mcp_tool_use

      - `id: string`

        pattern: ^[a-zA-Z0-9_-]+$

      - `input: map[unknown]`

      - `name: string`

        The name of the MCP tool

      - `server_name: string`

        The name of the MCP server

    - `BetaMCPToolResultBlock object`

      - `type: "mcp_tool_result"`

        default: mcp_tool_result

      - `content: string or array of BetaMCPToolResultContent`

        - `string`

        - `BetaMCPToolResultBlockContent = array of BetaMCPToolResultContent`

          - `BetaTextBlock object`

          - `BetaMCPToolResultImageBlock object`

            An image that an MCP tool returned. A `text` block takes the place of an image that is left out.

            - `type: "image"`

              default: image

            - `source: BetaBase64ImageSource`

              The image's media type and base64 data.

              - `BetaBase64ImageSource object`

                - `type: "base64"`

                - `data: string`

                  format: byte

                - `media_type: "image/jpeg" or "image/png" or "image/gif" or "image/webp"`

                  - `"image/jpeg"`

                  - `"image/png"`

                  - `"image/gif"`

                  - `"image/webp"`

      - `is_error: boolean`

        default: false

      - `tool_use_id: string`

        pattern: ^[a-zA-Z0-9_-]+$

    - `BetaContainerUploadBlock object`

      Response model for a file uploaded to the container.

      - `type: "container_upload"`

        default: container_upload

      - `file_id: string`

    - `BetaCompactionBlock object`

      A summary that stands in for the messages it summarizes.

      A block that carries a `signature` (the compact-2026-09-04 beta) never has
      null content. A block without a `signature` has null content when no
      summary was produced. A block with null content can be sent back as
      returned, and the server ignores it.

      - `type: "compaction"`

        default: compaction

      - `content: string or null`

        The summary text, or null when no summary was produced. Never null on a block that carries a `signature`.

      - `encrypted_content: string or null`

        Opaque metadata from prior compaction, to be round-tripped verbatim

      - `signature: optional string or null`

        Signature over the summary, to be sent back with the block verbatim

      - `tool_changes: optional array of BetaResponseToolAdditionBlock or BetaResponseToolRemovalBlock or null`

        Under compact-2026-09-04, the `tool_addition` and `tool_removal` blocks that take the request's `tools` to the tool set in effect when the summarized messages end. Absent, never `[]`, when those messages held no tool block or the server did not record the changes. The request's `tools` then apply after the summary, and a caller that still needs the changes sends them itself in a `role: "system"` message after the block. Send the block back unchanged. `null` and `[]` sent back mean absent.

        - `BetaResponseToolAdditionBlock object`

          An entry of a `compaction` block's `tool_changes`: a tool the
          compacted range made available, as a reference to a `tools` entry or
          MCP toolset, or as the tool definition in effect at the end of the
          range, by value. Send it back unchanged.

          - `type: "tool_addition"`

            default: tool_addition

          - `tool: BetaResponseToolChangeToolReference or BetaResponseToolChangeMCPToolReference or BetaResponseToolChangeMCPToolsetReference or BetaToolChangeToolDefinition`

            The tool made available: a reference to a `tools` entry or MCP toolset, or a `tool_definition` carrying the definition by value.

            - `BetaResponseToolChangeToolReference object`

              Reference to a single tool, by the name the model uses to call it, as
              a `compaction` block's `tool_changes` entry reports it: a tool
              declared in `tools` or defined by an earlier `tool_addition` block.
              Send it back unchanged with the block.

              - `type: "tool_reference"`

                default: tool_reference

              - `name: string`

            - `BetaResponseToolChangeMCPToolReference object`

              Reference to a single MCP tool, by its server and its name on that
              server, as a `compaction` block's `tool_changes` entry reports it.
              Send it back unchanged with the block.

              - `type: "mcp_tool_reference"`

                default: mcp_tool_reference

              - `name: string`

              - `server_name: string`

            - `BetaResponseToolChangeMCPToolsetReference object`

              Reference to every tool in the named MCP server's toolset, as a
              `compaction` block's `tool_changes` entry reports it. Send it back
              unchanged with the block.

              - `type: "mcp_toolset_reference"`

                default: mcp_toolset_reference

              - `server_name: string`

            - `BetaToolChangeToolDefinition object`

              A tool defined by value, as a `compaction` block's `tool_changes` entry
              reports it: `definition` is the tool's definition as it was sent, in the
              form of a `tools` entry, without `cache_control`. Send it back unchanged
              with the block.

              - `type: "tool_definition"`

                default: tool_definition

              - `definition: BetaResponseToolUnion`

                - `BetaResponseTool object`

                  A custom tool definition, as sent.

                  - `type: optional "custom" or null`

                  - `input_schema: BetaResponseToolInputSchema`

                    [JSON schema](https://json-schema.org/draft/2020-12) for this tool's input.

                    This defines the shape of the `input` that your tool accepts and that the model will produce.

                    - `type: "object"`

                    - `properties: optional map[unknown] or null`

                    - `required: optional array of string or null`

                  - `name: string`

                    Name of the tool.

                    This is how the tool will be called by the model and in `tool_use` blocks.

                    minLength: 1, maxLength: 128, pattern: ^[a-zA-Z0-9_-]{1,128}$

                  - `allowed_callers: optional array of "direct" or "code_execution_20250825" or "code_execution_20260120" or "code_execution_20260521"`

                    - `"direct"`

                    - `"code_execution_20250825"`

                    - `"code_execution_20260120"`

                    - `"code_execution_20260521"`

                  - `defer_loading: optional boolean`

                    If true, tool will not be included in initial system prompt. Only loaded when returned via tool_reference from tool search.

                  - `description: optional string`

                    Description of what this tool does.

                    Tool descriptions should be as detailed as possible. The more information that the model has about what the tool is and how to use it, the better it will perform. You can use natural language descriptions to reinforce important aspects of the tool input JSON schema.

                  - `eager_input_streaming: optional boolean or null`

                    Enable eager input streaming for this tool. When true, tool input parameters will be streamed incrementally as they are generated, and types will be inferred on-the-fly rather than buffering the full JSON output. When false, streaming is disabled for this tool even if the fine-grained-tool-streaming beta is active. When null (default), uses the default behavior based on beta headers.

                  - `input_examples: optional array of map[unknown]`

                  - `strict: optional boolean`

                    When true, guarantees schema validation on tool names and inputs

                - `BetaToolBash20241022 object`

                  - `type: "bash_20241022"`

                  - `name: "bash"`

                    Name of the tool.

                    This is how the tool will be called by the model and in `tool_use` blocks.

                  - `allowed_callers: optional array of "direct" or "code_execution_20250825" or "code_execution_20260120" or "code_execution_20260521"`

                    - `"direct"`

                    - `"code_execution_20250825"`

                    - `"code_execution_20260120"`

                    - `"code_execution_20260521"`

                  - `cache_control: optional BetaCacheControlEphemeral or null`

                    Create a cache control breakpoint at this content block.

                    - `type: "ephemeral"`

                    - `ttl: optional "5m" or "1h"`

                      The time-to-live for the cache control breakpoint.

                      This may be one the following values:

                      - `5m`: 5 minutes
                      - `1h`: 1 hour

                      Defaults to `5m`. See [prompt caching pricing](https://platform.claude.com/docs/en/build-with-claude/prompt-caching?sdk=http) for details.

                      - `"5m"`

                      - `"1h"`

                  - `defer_loading: optional boolean`

                    If true, tool will not be included in initial system prompt. Only loaded when returned via tool_reference from tool search.

                  - `input_examples: optional array of map[unknown]`

                  - `strict: optional boolean`

                    When true, guarantees schema validation on tool names and inputs

                - `BetaToolBash20250124 object`

                  - `type: "bash_20250124"`

                  - `name: "bash"`

                    Name of the tool.

                    This is how the tool will be called by the model and in `tool_use` blocks.

                  - `allowed_callers: optional array of "direct" or "code_execution_20250825" or "code_execution_20260120" or "code_execution_20260521"`

                    - `"direct"`

                    - `"code_execution_20250825"`

                    - `"code_execution_20260120"`

                    - `"code_execution_20260521"`

                  - `cache_control: optional BetaCacheControlEphemeral or null`

                    Create a cache control breakpoint at this content block.

                  - `defer_loading: optional boolean`

                    If true, tool will not be included in initial system prompt. Only loaded when returned via tool_reference from tool search.

                  - `input_examples: optional array of map[unknown]`

                  - `strict: optional boolean`

                    When true, guarantees schema validation on tool names and inputs

                - `BetaCodeExecutionTool20250522 object`

                  - `type: "code_execution_20250522"`

                  - `name: "code_execution"`

                    Name of the tool.

                    This is how the tool will be called by the model and in `tool_use` blocks.

                  - `allowed_callers: optional array of "direct" or "code_execution_20250825" or "code_execution_20260120" or "code_execution_20260521"`

                    - `"direct"`

                    - `"code_execution_20250825"`

                    - `"code_execution_20260120"`

                    - `"code_execution_20260521"`

                  - `cache_control: optional BetaCacheControlEphemeral or null`

                    Create a cache control breakpoint at this content block.

                  - `defer_loading: optional boolean`

                    If true, tool will not be included in initial system prompt. Only loaded when returned via tool_reference from tool search.

                  - `strict: optional boolean`

                    When true, guarantees schema validation on tool names and inputs

                - `BetaCodeExecutionTool20250825 object`

                  - `type: "code_execution_20250825"`

                  - `name: "code_execution"`

                    Name of the tool.

                    This is how the tool will be called by the model and in `tool_use` blocks.

                  - `allowed_callers: optional array of "direct" or "code_execution_20250825" or "code_execution_20260120" or "code_execution_20260521"`

                    - `"direct"`

                    - `"code_execution_20250825"`

                    - `"code_execution_20260120"`

                    - `"code_execution_20260521"`

                  - `cache_control: optional BetaCacheControlEphemeral or null`

                    Create a cache control breakpoint at this content block.

                  - `defer_loading: optional boolean`

                    If true, tool will not be included in initial system prompt. Only loaded when returned via tool_reference from tool search.

                  - `strict: optional boolean`

                    When true, guarantees schema validation on tool names and inputs

                - `BetaCodeExecutionTool20260120 object`

                  A `tools` entry for the code execution tool, version `code_execution_20260120`. It adds REPL state persistence to version `code_execution_20250825`.

                  REPL state persistence applies with programmatic tool calling. With it, the Python interpreter state, such as variable bindings, persists across requests that reuse the container.

                  See the [code execution tool guide](https://platform.claude.com/docs/en/agents-and-tools/tool-use/code-execution-tool?sdk=http#tool-versions) to learn what each tool version adds.

                  - `type: "code_execution_20260120"`

                  - `name: "code_execution"`

                    Name of the tool.

                    This is how the tool will be called by the model and in `tool_use` blocks.

                  - `allowed_callers: optional array of "direct" or "code_execution_20250825" or "code_execution_20260120" or "code_execution_20260521"`

                    - `"direct"`

                    - `"code_execution_20250825"`

                    - `"code_execution_20260120"`

                    - `"code_execution_20260521"`

                  - `cache_control: optional BetaCacheControlEphemeral or null`

                    Create a cache control breakpoint at this content block.

                  - `defer_loading: optional boolean`

                    If true, tool will not be included in initial system prompt. Only loaded when returned via tool_reference from tool search.

                  - `strict: optional boolean`

                    When true, guarantees schema validation on tool names and inputs

                - `BetaCodeExecutionTool20260521 object`

                  Code execution tool with REPL state persistence.

                  - `type: "code_execution_20260521"`

                  - `name: "code_execution"`

                    Name of the tool.

                    This is how the tool will be called by the model and in `tool_use` blocks.

                  - `allowed_callers: optional array of "direct" or "code_execution_20250825" or "code_execution_20260120" or "code_execution_20260521"`

                    - `"direct"`

                    - `"code_execution_20250825"`

                    - `"code_execution_20260120"`

                    - `"code_execution_20260521"`

                  - `cache_control: optional BetaCacheControlEphemeral or null`

                    Create a cache control breakpoint at this content block.

                  - `defer_loading: optional boolean`

                    If true, tool will not be included in initial system prompt. Only loaded when returned via tool_reference from tool search.

                  - `strict: optional boolean`

                    When true, guarantees schema validation on tool names and inputs

                - `BetaBrowserToolset20260801 object`

                  The browser toolset: a single `tools[]` entry (carrying no
                  `name`) that declares the browser tool family. The model is served
                  the family's tool with any members disabled via `configs` removed
                  from its schema.

                  - `type: "browser_toolset_20260801"`

                  - `cache_control: optional BetaCacheControlEphemeral or null`

                    Create a cache control breakpoint at this content block.

                  - `configs: optional BetaBrowserToolsetConfigs or null`

                    Sparse per-member overrides, keyed by member name. Absent, null, and {} are equivalent; a member's defaults apply wherever its key is absent.

                    - `type: optional BetaBrowserTypeConfig or null`

                      `type`'s config overrides.

                      - `defer_loading: optional boolean or null`

                        Defer loading for this member. Must resolve to the same value on every enabled member of the toolset.

                      - `enabled: optional boolean or null`

                        Whether this member is offered to the model. Default is per member, per the toolset's documentation. A member whose enabled resolves false is withheld from the served schema.

                    - `close_tab: optional BetaBrowserCloseTabConfig or null`

                      `close_tab`'s config overrides.

                      - `defer_loading: optional boolean or null`

                        Defer loading for this member. Must resolve to the same value on every enabled member of the toolset.

                      - `enabled: optional boolean or null`

                        Whether this member is offered to the model. Default is per member, per the toolset's documentation. A member whose enabled resolves false is withheld from the served schema.

                    - `double_click: optional BetaBrowserDoubleClickConfig or null`

                      `double_click`'s config overrides.

                      - `defer_loading: optional boolean or null`

                        Defer loading for this member. Must resolve to the same value on every enabled member of the toolset.

                      - `enabled: optional boolean or null`

                        Whether this member is offered to the model. Default is per member, per the toolset's documentation. A member whose enabled resolves false is withheld from the served schema.

                    - `file_upload: optional BetaBrowserFileUploadConfig or null`

                      `file_upload`'s config overrides.

                      - `defer_loading: optional boolean or null`

                        Defer loading for this member. Must resolve to the same value on every enabled member of the toolset.

                      - `enabled: optional boolean or null`

                        Whether this member is offered to the model. Default is per member, per the toolset's documentation. A member whose enabled resolves false is withheld from the served schema.

                    - `find: optional BetaBrowserFindConfig or null`

                      `find`'s config overrides.

                      - `defer_loading: optional boolean or null`

                        Defer loading for this member. Must resolve to the same value on every enabled member of the toolset.

                      - `enabled: optional boolean or null`

                        Whether this member is offered to the model. Default is per member, per the toolset's documentation. A member whose enabled resolves false is withheld from the served schema.

                    - `form_input: optional BetaBrowserFormInputConfig or null`

                      `form_input`'s config overrides.

                      - `defer_loading: optional boolean or null`

                        Defer loading for this member. Must resolve to the same value on every enabled member of the toolset.

                      - `enabled: optional boolean or null`

                        Whether this member is offered to the model. Default is per member, per the toolset's documentation. A member whose enabled resolves false is withheld from the served schema.

                    - `get_page_text: optional BetaBrowserGetPageTextConfig or null`

                      `get_page_text`'s config overrides.

                      - `defer_loading: optional boolean or null`

                        Defer loading for this member. Must resolve to the same value on every enabled member of the toolset.

                      - `enabled: optional boolean or null`

                        Whether this member is offered to the model. Default is per member, per the toolset's documentation. A member whose enabled resolves false is withheld from the served schema.

                    - `hold_key: optional BetaBrowserHoldKeyConfig or null`

                      `hold_key`'s config overrides.

                      - `defer_loading: optional boolean or null`

                        Defer loading for this member. Must resolve to the same value on every enabled member of the toolset.

                      - `enabled: optional boolean or null`

                        Whether this member is offered to the model. Default is per member, per the toolset's documentation. A member whose enabled resolves false is withheld from the served schema.

                    - `hover: optional BetaBrowserHoverConfig or null`

                      `hover`'s config overrides.

                      - `defer_loading: optional boolean or null`

                        Defer loading for this member. Must resolve to the same value on every enabled member of the toolset.

                      - `enabled: optional boolean or null`

                        Whether this member is offered to the model. Default is per member, per the toolset's documentation. A member whose enabled resolves false is withheld from the served schema.

                    - `javascript_exec: optional BetaBrowserJavaScriptExecConfig or null`

                      `javascript_exec`'s config overrides.

                      - `defer_loading: optional boolean or null`

                        Defer loading for this member. Must resolve to the same value on every enabled member of the toolset.

                      - `enabled: optional boolean or null`

                        Whether this member is offered to the model. Default is per member, per the toolset's documentation. A member whose enabled resolves false is withheld from the served schema.

                    - `key: optional BetaBrowserKeyConfig or null`

                      `key`'s config overrides.

                      - `defer_loading: optional boolean or null`

                        Defer loading for this member. Must resolve to the same value on every enabled member of the toolset.

                      - `enabled: optional boolean or null`

                        Whether this member is offered to the model. Default is per member, per the toolset's documentation. A member whose enabled resolves false is withheld from the served schema.

                    - `left_click: optional BetaBrowserLeftClickConfig or null`

                      `left_click`'s config overrides.

                      - `defer_loading: optional boolean or null`

                        Defer loading for this member. Must resolve to the same value on every enabled member of the toolset.

                      - `enabled: optional boolean or null`

                        Whether this member is offered to the model. Default is per member, per the toolset's documentation. A member whose enabled resolves false is withheld from the served schema.

                    - `left_click_drag: optional BetaBrowserLeftClickDragConfig or null`

                      `left_click_drag`'s config overrides.

                      - `defer_loading: optional boolean or null`

                        Defer loading for this member. Must resolve to the same value on every enabled member of the toolset.

                      - `enabled: optional boolean or null`

                        Whether this member is offered to the model. Default is per member, per the toolset's documentation. A member whose enabled resolves false is withheld from the served schema.

                    - `left_mouse_down: optional BetaBrowserLeftMouseDownConfig or null`

                      `left_mouse_down`'s config overrides.

                      - `defer_loading: optional boolean or null`

                        Defer loading for this member. Must resolve to the same value on every enabled member of the toolset.

                      - `enabled: optional boolean or null`

                        Whether this member is offered to the model. Default is per member, per the toolset's documentation. A member whose enabled resolves false is withheld from the served schema.

                    - `left_mouse_up: optional BetaBrowserLeftMouseUpConfig or null`

                      `left_mouse_up`'s config overrides.

                      - `defer_loading: optional boolean or null`

                        Defer loading for this member. Must resolve to the same value on every enabled member of the toolset.

                      - `enabled: optional boolean or null`

                        Whether this member is offered to the model. Default is per member, per the toolset's documentation. A member whose enabled resolves false is withheld from the served schema.

                    - `list_tabs: optional BetaBrowserListTabsConfig or null`

                      `list_tabs`'s config overrides.

                      - `defer_loading: optional boolean or null`

                        Defer loading for this member. Must resolve to the same value on every enabled member of the toolset.

                      - `enabled: optional boolean or null`

                        Whether this member is offered to the model. Default is per member, per the toolset's documentation. A member whose enabled resolves false is withheld from the served schema.

                    - `middle_click: optional BetaBrowserMiddleClickConfig or null`

                      `middle_click`'s config overrides.

                      - `defer_loading: optional boolean or null`

                        Defer loading for this member. Must resolve to the same value on every enabled member of the toolset.

                      - `enabled: optional boolean or null`

                        Whether this member is offered to the model. Default is per member, per the toolset's documentation. A member whose enabled resolves false is withheld from the served schema.

                    - `mouse_move: optional BetaBrowserMouseMoveConfig or null`

                      `mouse_move`'s config overrides.

                      - `defer_loading: optional boolean or null`

                        Defer loading for this member. Must resolve to the same value on every enabled member of the toolset.

                      - `enabled: optional boolean or null`

                        Whether this member is offered to the model. Default is per member, per the toolset's documentation. A member whose enabled resolves false is withheld from the served schema.

                    - `navigate: optional BetaBrowserNavigateConfig or null`

                      `navigate`'s config overrides.

                      - `defer_loading: optional boolean or null`

                        Defer loading for this member. Must resolve to the same value on every enabled member of the toolset.

                      - `enabled: optional boolean or null`

                        Whether this member is offered to the model. Default is per member, per the toolset's documentation. A member whose enabled resolves false is withheld from the served schema.

                    - `new_tab: optional BetaBrowserNewTabConfig or null`

                      `new_tab`'s config overrides.

                      - `defer_loading: optional boolean or null`

                        Defer loading for this member. Must resolve to the same value on every enabled member of the toolset.

                      - `enabled: optional boolean or null`

                        Whether this member is offered to the model. Default is per member, per the toolset's documentation. A member whose enabled resolves false is withheld from the served schema.

                    - `read_console: optional BetaBrowserReadConsoleConfig or null`

                      `read_console`'s config overrides.

                      - `defer_loading: optional boolean or null`

                        Defer loading for this member. Must resolve to the same value on every enabled member of the toolset.

                      - `enabled: optional boolean or null`

                        Whether this member is offered to the model. Default is per member, per the toolset's documentation. A member whose enabled resolves false is withheld from the served schema.

                    - `read_network: optional BetaBrowserReadNetworkConfig or null`

                      `read_network`'s config overrides.

                      - `defer_loading: optional boolean or null`

                        Defer loading for this member. Must resolve to the same value on every enabled member of the toolset.

                      - `enabled: optional boolean or null`

                        Whether this member is offered to the model. Default is per member, per the toolset's documentation. A member whose enabled resolves false is withheld from the served schema.

                    - `read_page: optional BetaBrowserReadPageConfig or null`

                      `read_page`'s config overrides.

                      - `defer_loading: optional boolean or null`

                        Defer loading for this member. Must resolve to the same value on every enabled member of the toolset.

                      - `enabled: optional boolean or null`

                        Whether this member is offered to the model. Default is per member, per the toolset's documentation. A member whose enabled resolves false is withheld from the served schema.

                    - `right_click: optional BetaBrowserRightClickConfig or null`

                      `right_click`'s config overrides.

                      - `defer_loading: optional boolean or null`

                        Defer loading for this member. Must resolve to the same value on every enabled member of the toolset.

                      - `enabled: optional boolean or null`

                        Whether this member is offered to the model. Default is per member, per the toolset's documentation. A member whose enabled resolves false is withheld from the served schema.

                    - `screenshot: optional BetaBrowserScreenshotConfig or null`

                      `screenshot`'s config overrides.

                      - `defer_loading: optional boolean or null`

                        Defer loading for this member. Must resolve to the same value on every enabled member of the toolset.

                      - `enabled: optional boolean or null`

                        Whether this member is offered to the model. Default is per member, per the toolset's documentation. A member whose enabled resolves false is withheld from the served schema.

                    - `scroll: optional BetaBrowserScrollConfig or null`

                      `scroll`'s config overrides.

                      - `defer_loading: optional boolean or null`

                        Defer loading for this member. Must resolve to the same value on every enabled member of the toolset.

                      - `enabled: optional boolean or null`

                        Whether this member is offered to the model. Default is per member, per the toolset's documentation. A member whose enabled resolves false is withheld from the served schema.

                    - `scroll_to: optional BetaBrowserScrollToConfig or null`

                      `scroll_to`'s config overrides.

                      - `defer_loading: optional boolean or null`

                        Defer loading for this member. Must resolve to the same value on every enabled member of the toolset.

                      - `enabled: optional boolean or null`

                        Whether this member is offered to the model. Default is per member, per the toolset's documentation. A member whose enabled resolves false is withheld from the served schema.

                    - `switch_tab: optional BetaBrowserSwitchTabConfig or null`

                      `switch_tab`'s config overrides.

                      - `defer_loading: optional boolean or null`

                        Defer loading for this member. Must resolve to the same value on every enabled member of the toolset.

                      - `enabled: optional boolean or null`

                        Whether this member is offered to the model. Default is per member, per the toolset's documentation. A member whose enabled resolves false is withheld from the served schema.

                    - `triple_click: optional BetaBrowserTripleClickConfig or null`

                      `triple_click`'s config overrides.

                      - `defer_loading: optional boolean or null`

                        Defer loading for this member. Must resolve to the same value on every enabled member of the toolset.

                      - `enabled: optional boolean or null`

                        Whether this member is offered to the model. Default is per member, per the toolset's documentation. A member whose enabled resolves false is withheld from the served schema.

                    - `wait: optional BetaBrowserWaitConfig or null`

                      `wait`'s config overrides.

                      - `defer_loading: optional boolean or null`

                        Defer loading for this member. Must resolve to the same value on every enabled member of the toolset.

                      - `enabled: optional boolean or null`

                        Whether this member is offered to the model. Default is per member, per the toolset's documentation. A member whose enabled resolves false is withheld from the served schema.

                    - `zoom: optional BetaBrowserZoomConfig or null`

                      `zoom`'s config overrides.

                      - `defer_loading: optional boolean or null`

                        Defer loading for this member. Must resolve to the same value on every enabled member of the toolset.

                      - `enabled: optional boolean or null`

                        Whether this member is offered to the model. Default is per member, per the toolset's documentation. A member whose enabled resolves false is withheld from the served schema.

                - `BetaToolComputerUse20241022 object`

                  - `type: "computer_20241022"`

                  - `display_height_px: number`

                    The height of the display in pixels.

                    minimum: 1

                  - `display_width_px: number`

                    The width of the display in pixels.

                    minimum: 1

                  - `name: "computer"`

                    Name of the tool.

                    This is how the tool will be called by the model and in `tool_use` blocks.

                  - `allowed_callers: optional array of "direct" or "code_execution_20250825" or "code_execution_20260120" or "code_execution_20260521"`

                    - `"direct"`

                    - `"code_execution_20250825"`

                    - `"code_execution_20260120"`

                    - `"code_execution_20260521"`

                  - `cache_control: optional BetaCacheControlEphemeral or null`

                    Create a cache control breakpoint at this content block.

                  - `defer_loading: optional boolean`

                    If true, tool will not be included in initial system prompt. Only loaded when returned via tool_reference from tool search.

                  - `display_number: optional number or null`

                    The X11 display number (e.g. 0, 1) for the display.

                    minimum: 0

                  - `input_examples: optional array of map[unknown]`

                  - `strict: optional boolean`

                    When true, guarantees schema validation on tool names and inputs

                - `BetaMemoryTool20250818 object`

                  - `type: "memory_20250818"`

                  - `name: "memory"`

                    Name of the tool.

                    This is how the tool will be called by the model and in `tool_use` blocks.

                  - `allowed_callers: optional array of "direct" or "code_execution_20250825" or "code_execution_20260120" or "code_execution_20260521"`

                    - `"direct"`

                    - `"code_execution_20250825"`

                    - `"code_execution_20260120"`

                    - `"code_execution_20260521"`

                  - `cache_control: optional BetaCacheControlEphemeral or null`

                    Create a cache control breakpoint at this content block.

                  - `defer_loading: optional boolean`

                    If true, tool will not be included in initial system prompt. Only loaded when returned via tool_reference from tool search.

                  - `input_examples: optional array of map[unknown]`

                  - `strict: optional boolean`

                    When true, guarantees schema validation on tool names and inputs

                - `BetaToolComputerUse20250124 object`

                  - `type: "computer_20250124"`

                  - `display_height_px: number`

                    The height of the display in pixels.

                    minimum: 1

                  - `display_width_px: number`

                    The width of the display in pixels.

                    minimum: 1

                  - `name: "computer"`

                    Name of the tool.

                    This is how the tool will be called by the model and in `tool_use` blocks.

                  - `allowed_callers: optional array of "direct" or "code_execution_20250825" or "code_execution_20260120" or "code_execution_20260521"`

                    - `"direct"`

                    - `"code_execution_20250825"`

                    - `"code_execution_20260120"`

                    - `"code_execution_20260521"`

                  - `cache_control: optional BetaCacheControlEphemeral or null`

                    Create a cache control breakpoint at this content block.

                  - `defer_loading: optional boolean`

                    If true, tool will not be included in initial system prompt. Only loaded when returned via tool_reference from tool search.

                  - `display_number: optional number or null`

                    The X11 display number (e.g. 0, 1) for the display.

                    minimum: 0

                  - `input_examples: optional array of map[unknown]`

                  - `strict: optional boolean`

                    When true, guarantees schema validation on tool names and inputs

                - `BetaToolTextEditor20241022 object`

                  - `type: "text_editor_20241022"`

                  - `name: "str_replace_editor"`

                    Name of the tool.

                    This is how the tool will be called by the model and in `tool_use` blocks.

                  - `allowed_callers: optional array of "direct" or "code_execution_20250825" or "code_execution_20260120" or "code_execution_20260521"`

                    - `"direct"`

                    - `"code_execution_20250825"`

                    - `"code_execution_20260120"`

                    - `"code_execution_20260521"`

                  - `cache_control: optional BetaCacheControlEphemeral or null`

                    Create a cache control breakpoint at this content block.

                  - `defer_loading: optional boolean`

                    If true, tool will not be included in initial system prompt. Only loaded when returned via tool_reference from tool search.

                  - `input_examples: optional array of map[unknown]`

                  - `strict: optional boolean`

                    When true, guarantees schema validation on tool names and inputs

                - `BetaToolComputerUse20251124 object`

                  - `type: "computer_20251124"`

                  - `display_height_px: number`

                    The height of the display in pixels.

                    minimum: 1

                  - `display_width_px: number`

                    The width of the display in pixels.

                    minimum: 1

                  - `name: "computer"`

                    Name of the tool.

                    This is how the tool will be called by the model and in `tool_use` blocks.

                  - `allowed_callers: optional array of "direct" or "code_execution_20250825" or "code_execution_20260120" or "code_execution_20260521"`

                    - `"direct"`

                    - `"code_execution_20250825"`

                    - `"code_execution_20260120"`

                    - `"code_execution_20260521"`

                  - `cache_control: optional BetaCacheControlEphemeral or null`

                    Create a cache control breakpoint at this content block.

                  - `defer_loading: optional boolean`

                    If true, tool will not be included in initial system prompt. Only loaded when returned via tool_reference from tool search.

                  - `display_number: optional number or null`

                    The X11 display number (e.g. 0, 1) for the display.

                    minimum: 0

                  - `enable_zoom: optional boolean`

                    Whether to enable an action to take a zoomed-in screenshot of the screen.

                  - `input_examples: optional array of map[unknown]`

                  - `strict: optional boolean`

                    When true, guarantees schema validation on tool names and inputs

                - `BetaComputerToolset20260801 object`

                  The computer toolset: a single `tools[]` entry (carrying no
                  `name`) that declares the computer tool family. The model is
                  served the family's tool with any members disabled via `configs`
                  removed from its schema. Every member is enabled by default, zoom
                  included. The single-tool options `display_number` and
                  `enable_zoom` are not fields of a toolset entry — it carries only
                  `type`, `configs`, and `cache_control`; zoom is controlled
                  via `configs.zoom.enabled`.

                  - `type: "computer_toolset_20260801"`

                  - `cache_control: optional BetaCacheControlEphemeral or null`

                    Create a cache control breakpoint at this content block.

                  - `configs: optional BetaComputerToolsetConfigs or null`

                    Sparse per-member overrides, keyed by member name. Absent, null, and {} are equivalent; a member's defaults apply wherever its key is absent.

                    - `type: optional BetaComputerTypeConfig or null`

                      `type`'s config overrides.

                      - `defer_loading: optional boolean or null`

                        Defer loading for this member. Must resolve to the same value on every enabled member of the toolset.

                      - `enabled: optional boolean or null`

                        Whether this member is offered to the model. Default is per member, per the toolset's documentation. A member whose enabled resolves false is withheld from the served schema.

                    - `cursor_position: optional BetaComputerCursorPositionConfig or null`

                      `cursor_position`'s config overrides.

                      - `defer_loading: optional boolean or null`

                        Defer loading for this member. Must resolve to the same value on every enabled member of the toolset.

                      - `enabled: optional boolean or null`

                        Whether this member is offered to the model. Default is per member, per the toolset's documentation. A member whose enabled resolves false is withheld from the served schema.

                    - `double_click: optional BetaComputerDoubleClickConfig or null`

                      `double_click`'s config overrides.

                      - `defer_loading: optional boolean or null`

                        Defer loading for this member. Must resolve to the same value on every enabled member of the toolset.

                      - `enabled: optional boolean or null`

                        Whether this member is offered to the model. Default is per member, per the toolset's documentation. A member whose enabled resolves false is withheld from the served schema.

                    - `hold_key: optional BetaComputerHoldKeyConfig or null`

                      `hold_key`'s config overrides.

                      - `defer_loading: optional boolean or null`

                        Defer loading for this member. Must resolve to the same value on every enabled member of the toolset.

                      - `enabled: optional boolean or null`

                        Whether this member is offered to the model. Default is per member, per the toolset's documentation. A member whose enabled resolves false is withheld from the served schema.

                    - `key: optional BetaComputerKeyConfig or null`

                      `key`'s config overrides.

                      - `defer_loading: optional boolean or null`

                        Defer loading for this member. Must resolve to the same value on every enabled member of the toolset.

                      - `enabled: optional boolean or null`

                        Whether this member is offered to the model. Default is per member, per the toolset's documentation. A member whose enabled resolves false is withheld from the served schema.

                    - `left_click: optional BetaComputerLeftClickConfig or null`

                      `left_click`'s config overrides.

                      - `defer_loading: optional boolean or null`

                        Defer loading for this member. Must resolve to the same value on every enabled member of the toolset.

                      - `enabled: optional boolean or null`

                        Whether this member is offered to the model. Default is per member, per the toolset's documentation. A member whose enabled resolves false is withheld from the served schema.

                    - `left_click_drag: optional BetaComputerLeftClickDragConfig or null`

                      `left_click_drag`'s config overrides.

                      - `defer_loading: optional boolean or null`

                        Defer loading for this member. Must resolve to the same value on every enabled member of the toolset.

                      - `enabled: optional boolean or null`

                        Whether this member is offered to the model. Default is per member, per the toolset's documentation. A member whose enabled resolves false is withheld from the served schema.

                    - `left_mouse_down: optional BetaComputerLeftMouseDownConfig or null`

                      `left_mouse_down`'s config overrides.

                      - `defer_loading: optional boolean or null`

                        Defer loading for this member. Must resolve to the same value on every enabled member of the toolset.

                      - `enabled: optional boolean or null`

                        Whether this member is offered to the model. Default is per member, per the toolset's documentation. A member whose enabled resolves false is withheld from the served schema.

                    - `left_mouse_up: optional BetaComputerLeftMouseUpConfig or null`

                      `left_mouse_up`'s config overrides.

                      - `defer_loading: optional boolean or null`

                        Defer loading for this member. Must resolve to the same value on every enabled member of the toolset.

                      - `enabled: optional boolean or null`

                        Whether this member is offered to the model. Default is per member, per the toolset's documentation. A member whose enabled resolves false is withheld from the served schema.

                    - `middle_click: optional BetaComputerMiddleClickConfig or null`

                      `middle_click`'s config overrides.

                      - `defer_loading: optional boolean or null`

                        Defer loading for this member. Must resolve to the same value on every enabled member of the toolset.

                      - `enabled: optional boolean or null`

                        Whether this member is offered to the model. Default is per member, per the toolset's documentation. A member whose enabled resolves false is withheld from the served schema.

                    - `mouse_move: optional BetaComputerMouseMoveConfig or null`

                      `mouse_move`'s config overrides.

                      - `defer_loading: optional boolean or null`

                        Defer loading for this member. Must resolve to the same value on every enabled member of the toolset.

                      - `enabled: optional boolean or null`

                        Whether this member is offered to the model. Default is per member, per the toolset's documentation. A member whose enabled resolves false is withheld from the served schema.

                    - `right_click: optional BetaComputerRightClickConfig or null`

                      `right_click`'s config overrides.

                      - `defer_loading: optional boolean or null`

                        Defer loading for this member. Must resolve to the same value on every enabled member of the toolset.

                      - `enabled: optional boolean or null`

                        Whether this member is offered to the model. Default is per member, per the toolset's documentation. A member whose enabled resolves false is withheld from the served schema.

                    - `screenshot: optional BetaComputerScreenshotConfig or null`

                      `screenshot`'s config overrides.

                      - `defer_loading: optional boolean or null`

                        Defer loading for this member. Must resolve to the same value on every enabled member of the toolset.

                      - `enabled: optional boolean or null`

                        Whether this member is offered to the model. Default is per member, per the toolset's documentation. A member whose enabled resolves false is withheld from the served schema.

                    - `scroll: optional BetaComputerScrollConfig or null`

                      `scroll`'s config overrides.

                      - `defer_loading: optional boolean or null`

                        Defer loading for this member. Must resolve to the same value on every enabled member of the toolset.

                      - `enabled: optional boolean or null`

                        Whether this member is offered to the model. Default is per member, per the toolset's documentation. A member whose enabled resolves false is withheld from the served schema.

                    - `triple_click: optional BetaComputerTripleClickConfig or null`

                      `triple_click`'s config overrides.

                      - `defer_loading: optional boolean or null`

                        Defer loading for this member. Must resolve to the same value on every enabled member of the toolset.

                      - `enabled: optional boolean or null`

                        Whether this member is offered to the model. Default is per member, per the toolset's documentation. A member whose enabled resolves false is withheld from the served schema.

                    - `wait: optional BetaComputerWaitConfig or null`

                      `wait`'s config overrides.

                      - `defer_loading: optional boolean or null`

                        Defer loading for this member. Must resolve to the same value on every enabled member of the toolset.

                      - `enabled: optional boolean or null`

                        Whether this member is offered to the model. Default is per member, per the toolset's documentation. A member whose enabled resolves false is withheld from the served schema.

                    - `zoom: optional BetaComputerZoomConfig or null`

                      `zoom`'s config overrides.

                      - `defer_loading: optional boolean or null`

                        Defer loading for this member. Must resolve to the same value on every enabled member of the toolset.

                      - `enabled: optional boolean or null`

                        Whether this member is offered to the model. Default is per member, per the toolset's documentation. A member whose enabled resolves false is withheld from the served schema.

                - `BetaToolTextEditor20250124 object`

                  - `type: "text_editor_20250124"`

                  - `name: "str_replace_editor"`

                    Name of the tool.

                    This is how the tool will be called by the model and in `tool_use` blocks.

                  - `allowed_callers: optional array of "direct" or "code_execution_20250825" or "code_execution_20260120" or "code_execution_20260521"`

                    - `"direct"`

                    - `"code_execution_20250825"`

                    - `"code_execution_20260120"`

                    - `"code_execution_20260521"`

                  - `cache_control: optional BetaCacheControlEphemeral or null`

                    Create a cache control breakpoint at this content block.

                  - `defer_loading: optional boolean`

                    If true, tool will not be included in initial system prompt. Only loaded when returned via tool_reference from tool search.

                  - `input_examples: optional array of map[unknown]`

                  - `strict: optional boolean`

                    When true, guarantees schema validation on tool names and inputs

                - `BetaToolTextEditor20250429 object`

                  - `type: "text_editor_20250429"`

                  - `name: "str_replace_based_edit_tool"`

                    Name of the tool.

                    This is how the tool will be called by the model and in `tool_use` blocks.

                  - `allowed_callers: optional array of "direct" or "code_execution_20250825" or "code_execution_20260120" or "code_execution_20260521"`

                    - `"direct"`

                    - `"code_execution_20250825"`

                    - `"code_execution_20260120"`

                    - `"code_execution_20260521"`

                  - `cache_control: optional BetaCacheControlEphemeral or null`

                    Create a cache control breakpoint at this content block.

                  - `defer_loading: optional boolean`

                    If true, tool will not be included in initial system prompt. Only loaded when returned via tool_reference from tool search.

                  - `input_examples: optional array of map[unknown]`

                  - `strict: optional boolean`

                    When true, guarantees schema validation on tool names and inputs

                - `BetaToolTextEditor20250728 object`

                  - `type: "text_editor_20250728"`

                  - `name: "str_replace_based_edit_tool"`

                    Name of the tool.

                    This is how the tool will be called by the model and in `tool_use` blocks.

                  - `allowed_callers: optional array of "direct" or "code_execution_20250825" or "code_execution_20260120" or "code_execution_20260521"`

                    - `"direct"`

                    - `"code_execution_20250825"`

                    - `"code_execution_20260120"`

                    - `"code_execution_20260521"`

                  - `cache_control: optional BetaCacheControlEphemeral or null`

                    Create a cache control breakpoint at this content block.

                  - `defer_loading: optional boolean`

                    If true, tool will not be included in initial system prompt. Only loaded when returned via tool_reference from tool search.

                  - `input_examples: optional array of map[unknown]`

                  - `max_characters: optional number or null`

                    Maximum number of characters to display when viewing a file. If not specified, defaults to displaying the full file.

                    minimum: 1

                  - `strict: optional boolean`

                    When true, guarantees schema validation on tool names and inputs

                - `BetaWebSearchTool20250305 object`

                  - `type: "web_search_20250305"`

                  - `name: "web_search"`

                    Name of the tool.

                    This is how the tool will be called by the model and in `tool_use` blocks.

                  - `allowed_callers: optional array of "direct" or "code_execution_20250825" or "code_execution_20260120" or "code_execution_20260521"`

                    - `"direct"`

                    - `"code_execution_20250825"`

                    - `"code_execution_20260120"`

                    - `"code_execution_20260521"`

                  - `allowed_domains: optional array of string or null`

                    If provided, only these domains will be included in results. Cannot be used alongside `blocked_domains`.

                  - `blocked_domains: optional array of string or null`

                    If provided, these domains will never appear in results. Cannot be used alongside `allowed_domains`.

                  - `cache_control: optional BetaCacheControlEphemeral or null`

                    Create a cache control breakpoint at this content block.

                  - `defer_loading: optional boolean`

                    If true, tool will not be included in initial system prompt. Only loaded when returned via tool_reference from tool search.

                  - `max_uses: optional number or null`

                    Maximum number of times the tool can be used in the API request.

                    minimum: 1

                  - `strict: optional boolean`

                    When true, guarantees schema validation on tool names and inputs

                  - `user_location: optional BetaUserLocation or null`

                    Parameters for the user's location. Used to provide more relevant search results.

                    - `type: "approximate"`

                    - `city: optional string or null`

                      The city of the user.

                      minLength: 1, maxLength: 255

                    - `country: optional string or null`

                      The two letter [ISO country code](https://en.wikipedia.org/wiki/ISO_3166-1_alpha-2) of the user.

                      minLength: 2, maxLength: 2

                    - `region: optional string or null`

                      The region of the user.

                      minLength: 1, maxLength: 255

                    - `timezone: optional string or null`

                      The [IANA timezone](https://nodatime.org/TimeZones) of the user.

                      minLength: 1, maxLength: 255

                - `BetaWebFetchTool20250910 object`

                  - `type: "web_fetch_20250910"`

                  - `name: "web_fetch"`

                    Name of the tool.

                    This is how the tool will be called by the model and in `tool_use` blocks.

                  - `allowed_callers: optional array of "direct" or "code_execution_20250825" or "code_execution_20260120" or "code_execution_20260521"`

                    - `"direct"`

                    - `"code_execution_20250825"`

                    - `"code_execution_20260120"`

                    - `"code_execution_20260521"`

                  - `allowed_domains: optional array of string or null`

                    List of domains to allow fetching from

                  - `blocked_domains: optional array of string or null`

                    List of domains to block fetching from

                  - `cache_control: optional BetaCacheControlEphemeral or null`

                    Create a cache control breakpoint at this content block.

                  - `citations: optional BetaCitationsConfigParam or null`

                    Citations configuration for fetched documents. Citations are disabled by default.

                    - `enabled: optional boolean`

                  - `defer_loading: optional boolean`

                    If true, tool will not be included in initial system prompt. Only loaded when returned via tool_reference from tool search.

                  - `max_content_tokens: optional number or null`

                    Maximum number of tokens used by including web page text content in the context. The limit is approximate and does not apply to binary content such as PDFs.

                    minimum: 1

                  - `max_uses: optional number or null`

                    Maximum number of times the tool can be used in the API request.

                    minimum: 1

                  - `strict: optional boolean`

                    When true, guarantees schema validation on tool names and inputs

                  - `url_sources: optional BetaWebFetchURLSources or null`

                    Which sources contribute to the set of URLs the tool may fetch. Omitted means every source.

                    - `client_tool_results: optional BetaWebFetchURLSourceAll or BetaWebFetchURLSourceNone or BetaWebFetchURLSourceOnly or BetaWebFetchURLSourceExcept`

                      Which client tools' results contribute fetchable URLs: "all", "none", or an only or except list of client tool names from tools[].

                      - `BetaWebFetchURLSourceAll object`

                        The `url_sources` variant under which a source contributes in
                        full: every result of the tool filter's source, or all user input.

                        - `type: "all"`

                      - `BetaWebFetchURLSourceNone object`

                        The `url_sources` variant under which a source contributes nothing:
                        no result of the tool filter's source, or no user input.

                        - `type: "none"`

                      - `BetaWebFetchURLSourceOnly object`

                        The tool filter variant under which only the named tools' results
                        contribute.

                        - `type: "only"`

                        - `tools: array of BetaWebFetchURLSourceToolReference`

                          - `type: "tool_reference"`

                          - `name: string`

                      - `BetaWebFetchURLSourceExcept object`

                        The tool filter variant under which every result but the named
                        tools' contributes.

                        - `type: "except"`

                        - `tools: array of BetaWebFetchURLSourceToolReference`

                          - `type: "tool_reference"`

                          - `name: string`

                    - `server_tool_results: optional BetaWebFetchURLSourceAll or BetaWebFetchURLSourceNone or BetaWebFetchURLSourceOnly or BetaWebFetchURLSourceExcept`

                      Which server tools' results contribute fetchable URLs: "all", "none", or an only or except list of server tool names from tools[]; only web_search and web_fetch results ever contribute.

                      - `BetaWebFetchURLSourceAll object`

                        The `url_sources` variant under which a source contributes in
                        full: every result of the tool filter's source, or all user input.

                      - `BetaWebFetchURLSourceNone object`

                        The `url_sources` variant under which a source contributes nothing:
                        no result of the tool filter's source, or no user input.

                      - `BetaWebFetchURLSourceOnly object`

                        The tool filter variant under which only the named tools' results
                        contribute.

                      - `BetaWebFetchURLSourceExcept object`

                        The tool filter variant under which every result but the named
                        tools' contributes.

                    - `user_input: optional BetaWebFetchURLSourceAll or BetaWebFetchURLSourceNone`

                      Whether URLs in user messages are fetchable: "all" or "none".

                      - `BetaWebFetchURLSourceAll object`

                        The `url_sources` variant under which a source contributes in
                        full: every result of the tool filter's source, or all user input.

                      - `BetaWebFetchURLSourceNone object`

                        The `url_sources` variant under which a source contributes nothing:
                        no result of the tool filter's source, or no user input.

                - `BetaWebSearchTool20260209 object`

                  - `type: "web_search_20260209"`

                  - `name: "web_search"`

                    Name of the tool.

                    This is how the tool will be called by the model and in `tool_use` blocks.

                  - `allowed_callers: optional array of "direct" or "code_execution_20250825" or "code_execution_20260120" or "code_execution_20260521"`

                    - `"direct"`

                    - `"code_execution_20250825"`

                    - `"code_execution_20260120"`

                    - `"code_execution_20260521"`

                  - `allowed_domains: optional array of string or null`

                    If provided, only these domains will be included in results. Cannot be used alongside `blocked_domains`.

                  - `blocked_domains: optional array of string or null`

                    If provided, these domains will never appear in results. Cannot be used alongside `allowed_domains`.

                  - `cache_control: optional BetaCacheControlEphemeral or null`

                    Create a cache control breakpoint at this content block.

                  - `defer_loading: optional boolean`

                    If true, tool will not be included in initial system prompt. Only loaded when returned via tool_reference from tool search.

                  - `max_uses: optional number or null`

                    Maximum number of times the tool can be used in the API request.

                    minimum: 1

                  - `strict: optional boolean`

                    When true, guarantees schema validation on tool names and inputs

                  - `user_location: optional BetaUserLocation or null`

                    Parameters for the user's location. Used to provide more relevant search results.

                - `BetaWebFetchTool20260209 object`

                  - `type: "web_fetch_20260209"`

                  - `name: "web_fetch"`

                    Name of the tool.

                    This is how the tool will be called by the model and in `tool_use` blocks.

                  - `allowed_callers: optional array of "direct" or "code_execution_20250825" or "code_execution_20260120" or "code_execution_20260521"`

                    - `"direct"`

                    - `"code_execution_20250825"`

                    - `"code_execution_20260120"`

                    - `"code_execution_20260521"`

                  - `allowed_domains: optional array of string or null`

                    List of domains to allow fetching from

                  - `blocked_domains: optional array of string or null`

                    List of domains to block fetching from

                  - `cache_control: optional BetaCacheControlEphemeral or null`

                    Create a cache control breakpoint at this content block.

                  - `citations: optional BetaCitationsConfigParam or null`

                    Citations configuration for fetched documents. Citations are disabled by default.

                  - `defer_loading: optional boolean`

                    If true, tool will not be included in initial system prompt. Only loaded when returned via tool_reference from tool search.

                  - `max_content_tokens: optional number or null`

                    Maximum number of tokens used by including web page text content in the context. The limit is approximate and does not apply to binary content such as PDFs.

                    minimum: 1

                  - `max_uses: optional number or null`

                    Maximum number of times the tool can be used in the API request.

                    minimum: 1

                  - `strict: optional boolean`

                    When true, guarantees schema validation on tool names and inputs

                  - `url_sources: optional BetaWebFetchURLSources or null`

                    Which sources contribute to the set of URLs the tool may fetch. Omitted means every source.

                - `BetaWebFetchTool20260309 object`

                  Web fetch tool with use_cache parameter for bypassing cached content.

                  - `type: "web_fetch_20260309"`

                  - `name: "web_fetch"`

                    Name of the tool.

                    This is how the tool will be called by the model and in `tool_use` blocks.

                  - `allowed_callers: optional array of "direct" or "code_execution_20250825" or "code_execution_20260120" or "code_execution_20260521"`

                    - `"direct"`

                    - `"code_execution_20250825"`

                    - `"code_execution_20260120"`

                    - `"code_execution_20260521"`

                  - `allowed_domains: optional array of string or null`

                    List of domains to allow fetching from

                  - `blocked_domains: optional array of string or null`

                    List of domains to block fetching from

                  - `cache_control: optional BetaCacheControlEphemeral or null`

                    Create a cache control breakpoint at this content block.

                  - `citations: optional BetaCitationsConfigParam or null`

                    Citations configuration for fetched documents. Citations are disabled by default.

                  - `defer_loading: optional boolean`

                    If true, tool will not be included in initial system prompt. Only loaded when returned via tool_reference from tool search.

                  - `max_content_tokens: optional number or null`

                    Maximum number of tokens used by including web page text content in the context. The limit is approximate and does not apply to binary content such as PDFs.

                    minimum: 1

                  - `max_uses: optional number or null`

                    Maximum number of times the tool can be used in the API request.

                    minimum: 1

                  - `strict: optional boolean`

                    When true, guarantees schema validation on tool names and inputs

                  - `url_sources: optional BetaWebFetchURLSources or null`

                    Which sources contribute to the set of URLs the tool may fetch. Omitted means every source.

                  - `use_cache: optional boolean`

                    Whether to use cached content. Set to false to bypass the cache and fetch fresh content. Only set to false when the user explicitly requests fresh content or when fetching rapidly-changing sources.

                - `BetaWebSearchTool20260318 object`

                  - `type: "web_search_20260318"`

                  - `name: "web_search"`

                    Name of the tool.

                    This is how the tool will be called by the model and in `tool_use` blocks.

                  - `allowed_callers: optional array of "direct" or "code_execution_20250825" or "code_execution_20260120" or "code_execution_20260521"`

                    - `"direct"`

                    - `"code_execution_20250825"`

                    - `"code_execution_20260120"`

                    - `"code_execution_20260521"`

                  - `allowed_domains: optional array of string or null`

                    If provided, only these domains will be included in results. Cannot be used alongside `blocked_domains`.

                  - `blocked_domains: optional array of string or null`

                    If provided, these domains will never appear in results. Cannot be used alongside `allowed_domains`.

                  - `cache_control: optional BetaCacheControlEphemeral or null`

                    Create a cache control breakpoint at this content block.

                  - `defer_loading: optional boolean`

                    If true, tool will not be included in initial system prompt. Only loaded when returned via tool_reference from tool search.

                  - `max_uses: optional number or null`

                    Maximum number of times the tool can be used in the API request.

                    minimum: 1

                  - `response_inclusion: optional "full" or "excluded"`

                    How this tool's result blocks appear in the API response when the result was consumed by a completed code_execution call in the same turn. 'full' returns the complete content (default). 'excluded' drops the nested server_tool_use and result block pair entirely. Results from direct calls, or from code_execution calls that paused before completing, are always returned in full so they can be sent back on the next turn.

                    - `"full"`

                    - `"excluded"`

                  - `strict: optional boolean`

                    When true, guarantees schema validation on tool names and inputs

                  - `user_location: optional BetaUserLocation or null`

                    Parameters for the user's location. Used to provide more relevant search results.

                - `BetaWebFetchTool20260318 object`

                  - `type: "web_fetch_20260318"`

                  - `name: "web_fetch"`

                    Name of the tool.

                    This is how the tool will be called by the model and in `tool_use` blocks.

                  - `allowed_callers: optional array of "direct" or "code_execution_20250825" or "code_execution_20260120" or "code_execution_20260521"`

                    - `"direct"`

                    - `"code_execution_20250825"`

                    - `"code_execution_20260120"`

                    - `"code_execution_20260521"`

                  - `allowed_domains: optional array of string or null`

                    List of domains to allow fetching from

                  - `blocked_domains: optional array of string or null`

                    List of domains to block fetching from

                  - `cache_control: optional BetaCacheControlEphemeral or null`

                    Create a cache control breakpoint at this content block.

                  - `citations: optional BetaCitationsConfigParam or null`

                    Citations configuration for fetched documents. Citations are disabled by default.

                  - `defer_loading: optional boolean`

                    If true, tool will not be included in initial system prompt. Only loaded when returned via tool_reference from tool search.

                  - `max_content_tokens: optional number or null`

                    Maximum number of tokens used by including web page text content in the context. The limit is approximate and does not apply to binary content such as PDFs.

                    minimum: 1

                  - `max_uses: optional number or null`

                    Maximum number of times the tool can be used in the API request.

                    minimum: 1

                  - `response_inclusion: optional "full" or "excluded"`

                    How this tool's result blocks appear in the API response when the result was consumed by a completed code_execution call in the same turn. 'full' returns the complete content (default). 'excluded' drops the nested server_tool_use and result block pair entirely. Results from direct calls, or from code_execution calls that paused before completing, are always returned in full so they can be sent back on the next turn.

                    - `"full"`

                    - `"excluded"`

                  - `strict: optional boolean`

                    When true, guarantees schema validation on tool names and inputs

                  - `url_sources: optional BetaWebFetchURLSources or null`

                    Which sources contribute to the set of URLs the tool may fetch. Omitted means every source.

                  - `use_cache: optional boolean`

                    Whether to use cached content. Set to false to bypass the cache and fetch fresh content. Only set to false when the user explicitly requests fresh content or when fetching rapidly-changing sources.

                - `BetaAdvisorTool20260301 object`

                  - `type: "advisor_20260301"`

                  - `model: Model`

                    The model that will complete your prompt.

                    See [models](https://docs.anthropic.com/en/docs/models-overview) for additional details and options.

                    - `"claude-opus-5-6"`

                      Powerful intelligence for coding, knowledge work, and long-running agents

                    - `"claude-sonnet-5-6"`

                      Efficient model for coding and agents

                    - `"claude-fable-5-2"`

                      Built for the most ambitious work in coding, enterprise workflows, and the sciences

                    - `"claude-mythos-5-2"`

                      Built for the most demanding cybersecurity and life sciences research, available through verification programs

                    - `"claude-haiku-5-5"`

                      Fastest model for high-volume, real-time tasks

                    - `"claude-sonnet-5-5"`

                      Efficient model for coding and agents

                    - `"claude-fable-5-1"`

                      Frontier intelligence for ambitious tasks across coding, scientific discovery, and enterprise workflows

                    - `"claude-opus-5-5"`

                      Powerful intelligence for coding, knowledge work, and long-running agents

                    - `"claude-mythos-5-1"`

                      Our most capable model for cybersecurity and biology research, available through trusted access programs

                    - `"claude-sonnet-5"`

                      Efficient model for coding and agents

                    - `"claude-fable-5"`

                      Next generation of intelligence for the hardest knowledge work and coding problems

                    - `"claude-mythos-5"`

                      Most capable model for cybersecurity and biology research

                    - `"claude-opus-5"`

                      Powerful intelligence for long-running agents and coding

                    - `"claude-opus-4-8"`

                      Powerful intelligence for long-running agents and coding

                    - `"claude-opus-4-7"`

                      Powerful intelligence for long-running agents and coding

                    - `"claude-opus-4-6"`

                      Powerful intelligence for long-running agents and coding

                    - `"claude-sonnet-4-6"`

                      Best combination of speed and intelligence

                    - `"claude-haiku-4-5"`

                    - `"claude-haiku-4-5-20251001"`

                    - `"claude-opus-4-5"`

                      **Deprecated**: Will reach end-of-life on January 22, 2027. Please migrate to claude-opus-5-5. Visit https://docs.anthropic.com/en/docs/resources/model-deprecations for more information.

                      Powerful intelligence for long-running agents and coding

                    - `"claude-opus-4-5-20251101"`

                      **Deprecated**: Will reach end-of-life on January 22, 2027. Please migrate to claude-opus-5-5. Visit https://docs.anthropic.com/en/docs/resources/model-deprecations for more information.

                      Powerful intelligence for long-running agents and coding

                    - `string`

                  - `name: "advisor"`

                    Name of the tool.

                    This is how the tool will be called by the model and in `tool_use` blocks.

                  - `allowed_callers: optional array of "direct" or "code_execution_20250825" or "code_execution_20260120" or "code_execution_20260521"`

                    - `"direct"`

                    - `"code_execution_20250825"`

                    - `"code_execution_20260120"`

                    - `"code_execution_20260521"`

                  - `cache_control: optional BetaCacheControlEphemeral or null`

                    Create a cache control breakpoint at this content block.

                  - `caching: optional BetaCacheControlEphemeral or null`

                    Caching for the advisor's own prompt. When set, each advisor call writes a cache entry at the given TTL so subsequent calls in the same conversation read the stable prefix. When omitted, the advisor prompt is not cached.

                  - `defer_loading: optional boolean`

                    If true, tool will not be included in initial system prompt. Only loaded when returned via tool_reference from tool search.

                  - `max_tokens: optional number or null`

                    Bounds the advisor's total output (thinking + text) per call. When the advisor hits this cap, the returned advisor_result or advisor_redacted_result block carries stop_reason='max_tokens', and a truncation note is appended to the advice text the worker model sees (inside the encrypted blob in redacted mode). When set, the API also passes the advisor its remaining-token budget, so the advisor shapes its output toward the cap. When omitted, the advisor model's default output cap applies and the API doesn't pass a budget.

                    minimum: 1024

                  - `max_uses: optional number or null`

                    Maximum number of times the tool can be used in the API request.

                    minimum: 1

                  - `strict: optional boolean`

                    When true, guarantees schema validation on tool names and inputs

                - `BetaToolSearchToolBM25_20251119 object`

                  - `type: "tool_search_tool_bm25_20251119" or "tool_search_tool_bm25"`

                    - `"tool_search_tool_bm25_20251119"`

                    - `"tool_search_tool_bm25"`

                  - `name: "tool_search_tool_bm25"`

                    Name of the tool.

                    This is how the tool will be called by the model and in `tool_use` blocks.

                  - `allowed_callers: optional array of "direct" or "code_execution_20250825" or "code_execution_20260120" or "code_execution_20260521"`

                    - `"direct"`

                    - `"code_execution_20250825"`

                    - `"code_execution_20260120"`

                    - `"code_execution_20260521"`

                  - `cache_control: optional BetaCacheControlEphemeral or null`

                    Create a cache control breakpoint at this content block.

                  - `defer_loading: optional boolean`

                    If true, tool will not be included in initial system prompt. Only loaded when returned via tool_reference from tool search.

                  - `strict: optional boolean`

                    When true, guarantees schema validation on tool names and inputs

                - `BetaToolSearchToolRegex20251119 object`

                  - `type: "tool_search_tool_regex_20251119" or "tool_search_tool_regex"`

                    - `"tool_search_tool_regex_20251119"`

                    - `"tool_search_tool_regex"`

                  - `name: "tool_search_tool_regex"`

                    Name of the tool.

                    This is how the tool will be called by the model and in `tool_use` blocks.

                  - `allowed_callers: optional array of "direct" or "code_execution_20250825" or "code_execution_20260120" or "code_execution_20260521"`

                    - `"direct"`

                    - `"code_execution_20250825"`

                    - `"code_execution_20260120"`

                    - `"code_execution_20260521"`

                  - `cache_control: optional BetaCacheControlEphemeral or null`

                    Create a cache control breakpoint at this content block.

                  - `defer_loading: optional boolean`

                    If true, tool will not be included in initial system prompt. Only loaded when returned via tool_reference from tool search.

                  - `strict: optional boolean`

                    When true, guarantees schema validation on tool names and inputs

                - `BetaMCPToolset object`

                  Configuration for a group of tools from an MCP server.

                  Allows configuring enabled status and defer_loading for all tools
                  from an MCP server, with optional per-tool overrides.

                  - `type: "mcp_toolset"`

                  - `mcp_server_name: string`

                    Name of the MCP server to configure tools for

                    minLength: 1, maxLength: 255

                  - `cache_control: optional BetaCacheControlEphemeral or null`

                    Create a cache control breakpoint at this content block.

                  - `configs: optional map[BetaMCPToolConfig] or null`

                    Configuration overrides for specific tools, keyed by tool name

                    - `defer_loading: optional boolean`

                    - `enabled: optional boolean`

                  - `default_config: optional BetaMCPToolDefaultConfig`

                    Default configuration applied to all tools from this server

                    - `defer_loading: optional boolean`

                    - `enabled: optional boolean`

                  - `tools: optional array of BetaMCPToolParam or null`

                    The server's tool listing, pinned: when present, the server is not asked for its tools before sampling and exactly these entries, with `default_config` and `configs` applied, are the toolset's tools. Copy it from the `mcp_tool_listing` block of an earlier response.

                    - `input_schema: map[unknown]`

                      The tool's input schema as the MCP server lists it, verbatim.

                    - `name: string`

                      The tool's name as the MCP server lists it (not prefixed with the server name).

                      minLength: 1

                    - `description: optional string or null`

                      The tool's description as the MCP server lists it.

                - `BetaWaitTool20261101 object`

                  The tool that the model calls when it has nothing to do until a running
                  tool call has a result.

                  Declare it from the first request of a conversation, so that `tools` does not
                  change midway. A request must declare it once `messages` holds a `tool_result`
                  whose `status` is `running`, or a later result for the same call.

                  The API does not wait. After a `wait` call, send your next request when a
                  result is ready, or when any `timeout_seconds` in the `wait` call's input or
                  your `max_wait_seconds` has passed. In that request, answer the `wait` call
                  with a `tool_result` of its own, and send each ready result as a `tool_result`
                  with the `tool_use_id` of the call that it belongs to.

                  - `type: "wait_20261101"`

                  - `name: "wait"`

                    Name of the tool.

                    This is how the tool will be called by the model and in `tool_use` blocks.

                  - `cache_control: optional BetaCacheControlEphemeral or null`

                    Create a cache control breakpoint at this content block.

                  - `max_wait_seconds: optional number`

                    The longest that one wait may last, in seconds. The model is told this limit. The API does not enforce it, so your code must end the wait.

                    minimum: 1, maximum: 86400

        - `BetaResponseToolRemovalBlock object`

          An entry of a `compaction` block's `tool_changes`: a tool of the
          request's `tools` (or an MCP tool or toolset) that the compacted range
          withdrew. Send it back unchanged.

          - `type: "tool_removal"`

            default: tool_removal

          - `tool: BetaResponseToolChangeToolReference or BetaResponseToolChangeMCPToolReference or BetaResponseToolChangeMCPToolsetReference`

            A reference to the withdrawn `tools` entry, MCP tool or MCP toolset.

            - `BetaResponseToolChangeToolReference object`

              Reference to a single tool, by the name the model uses to call it, as
              a `compaction` block's `tool_changes` entry reports it: a tool
              declared in `tools` or defined by an earlier `tool_addition` block.
              Send it back unchanged with the block.

            - `BetaResponseToolChangeMCPToolReference object`

              Reference to a single MCP tool, by its server and its name on that
              server, as a `compaction` block's `tool_changes` entry reports it.
              Send it back unchanged with the block.

            - `BetaResponseToolChangeMCPToolsetReference object`

              Reference to every tool in the named MCP server's toolset, as a
              `compaction` block's `tool_changes` entry reports it. Send it back
              unchanged with the block.

    - `BetaFallbackBlock object`

      Marks the point in `content` where one model's output gives way to the next.

      One block appears per hop where a preceding model actually ran this turn and
      declined. A turn where no preceding model ran and declined has no such
      boundary and carries no block — the signal for whether a fallback model
      served the response is the presence of a `fallback_message` entry in
      `usage.iterations`, not this block.

      The block is treated like a server-tool content block for streaming: it
      arrives via the standard `content_block_start` / `content_block_stop`
      pair and carries no deltas.

      - `type: "fallback"`

        default: fallback

      - `from: BetaFallbackInfo`

        The model whose output ends at this point — the model that declined at this hop. When the declining hop is the requested model, its `model` echoes the top-level `model` string the caller sent (alias or canonical); when the declining hop is a fallback model, its `model` is that model's canonical id.

        - `model: Model`

          The model that will complete your prompt.

          See [models](https://docs.anthropic.com/en/docs/models-overview) for additional details and options.

      - `to: BetaFallbackInfo`

        The fallback model producing the content that follows this block. Its `model` is always the canonical id.

      - `trigger: BetaFallbackRefusalTrigger`

        What caused the `from` model to hand over at this hop.

        - `type: "refusal"`

          default: refusal

        - `category: "cyber" or "bio" or "frontier_llm" or 3 more or null`

          The policy category that triggered the `from` model's refusal at this hop. `null` when the refusal doesn't map to a named category. Same vocabulary as `stop_details.category`.

          - `"cyber"`

            The request could enable cyber harm, such as malware or exploit development. Benign cybersecurity work can also trigger this category.

          - `"bio"`

            The request could enable biological harm, such as dangerous lab methods. Beneficial life sciences work can also trigger this category.

          - `"frontier_llm"`

            The request may involve work that could speed up frontier AI development. Adjacent AI research work can also trigger this category.

          - `"reasoning_extraction"`

            The request asks the model to reproduce its internal reasoning in the response text. To get reasoning in a structured form instead, use [adaptive thinking](https://platform.claude.com/docs/en/build-with-claude/adaptive-thinking?sdk=http).

          - `"general_harms"`

            The request could be related to an area that was determined as harmful. Benign work might sometimes trigger this category.

          - `"cryptanalysis"`

            The request could help with research aimed at breaking widely used cryptography deployed in real-world systems, including legacy or deprecated schemes, or at solving the math problems that this cryptography relies on. Benign math and cybersecurity work can also trigger this category.

    - `BetaMCPToolListingBlock object`

      The tool listing the server fetched from an MCP server while producing
      this response. Send the assistant message back unchanged, this block
      included, so later requests use this listing instead of asking the MCP
      server again.

      - `type: "mcp_tool_listing"`

        default: mcp_tool_listing

      - `mcp_server_name: string`

      - `tools: array of BetaMCPTool`

        - `input_schema: map[unknown]`

        - `name: string`

        - `description: optional string`

  - `context_management: BetaContextManagementResponse or null`

    Context management response.

    Information about context management strategies applied during the request.

    - `applied_edits: array of BetaClearToolUses20250919EditResponse or BetaClearThinking20251015EditResponse`

      List of context management edits that were applied.

      - `BetaClearToolUses20250919EditResponse object`

        - `type: "clear_tool_uses_20250919"`

          The type of context management edit applied.

          default: clear_tool_uses_20250919

        - `cleared_input_tokens: number`

          Number of input tokens cleared by this edit.

          minimum: 0

        - `cleared_tool_uses: number`

          Number of tool uses that were cleared.

          minimum: 0

      - `BetaClearThinking20251015EditResponse object`

        - `type: "clear_thinking_20251015"`

          The type of context management edit applied.

          default: clear_thinking_20251015

        - `cleared_input_tokens: number`

          Number of input tokens cleared by this edit.

          minimum: 0

        - `cleared_thinking_turns: number`

          Number of thinking turns that were cleared.

          minimum: 0

  - `diagnostics: BetaDiagnostics or null`

    Request-level diagnostics. `null` when the request did not supply `diagnostics`, or when it did and no prompt-cache divergence was detected.

    - `cache_miss_reason: BetaCacheMissReason or null`

      Explains why the prompt cache could not fully reuse the prefix from the request identified by `diagnostics.previous_message_id`. `null` means diagnosis is still pending — the response was serialized before the background comparison completed.

      - `BetaCacheMissModelChanged object`

        A `cache_miss_reason` for a request whose `model` or `speed` differs from the previous request's.

        See the [cache diagnostics guide](https://platform.claude.com/docs/en/build-with-claude/cache-diagnostics?sdk=http#cache-miss-reason-types) to learn what to change for each reason.

        - `type: "model_changed"`

          default: model_changed

        - `cache_missed_input_tokens: number`

          Approximate number of input tokens that would have been read from cache had the prefix matched the previous request.

      - `BetaCacheMissSystemChanged object`

        A `cache_miss_reason` for a request whose `system` differs from the previous request's.

        See the [cache diagnostics guide](https://platform.claude.com/docs/en/build-with-claude/cache-diagnostics?sdk=http#cache-miss-reason-types) to learn what to change for each reason.

        - `type: "system_changed"`

          default: system_changed

        - `cache_missed_input_tokens: number`

          Approximate number of input tokens that would have been read from cache had the prefix matched the previous request.

      - `BetaCacheMissToolsChanged object`

        A `cache_miss_reason` for a request whose `tools` differ from the previous request's, for example because tools were added, removed, or reordered.

        See the [cache diagnostics guide](https://platform.claude.com/docs/en/build-with-claude/cache-diagnostics?sdk=http#cache-miss-reason-types) to learn what to change for each reason.

        - `type: "tools_changed"`

          default: tools_changed

        - `cache_missed_input_tokens: number`

          Approximate number of input tokens that would have been read from cache had the prefix matched the previous request.

      - `BetaCacheMissMessagesChanged object`

        A `cache_miss_reason` for a request whose `messages` differ from the previous request's in an earlier entry, instead of only having entries appended. The `model`, `system`, and `tools` match.

        See the [cache diagnostics guide](https://platform.claude.com/docs/en/build-with-claude/cache-diagnostics?sdk=http#cache-miss-reason-types) to learn what to change for each reason.

        - `type: "messages_changed"`

          default: messages_changed

        - `cache_missed_input_tokens: number`

          Approximate number of input tokens that would have been read from cache had the prefix matched the previous request.

      - `BetaCacheMissPreviousMessageNotFound object`

        A `cache_miss_reason` for when the API doesn't have a stored record of the request that `diagnostics.previous_message_id` references.

        This doesn't mean that this request changed.

        See the [cache diagnostics guide](https://platform.claude.com/docs/en/build-with-claude/cache-diagnostics?sdk=http#cache-miss-reason-types) to learn what to change for each reason.

        - `type: "previous_message_not_found"`

          default: previous_message_not_found

      - `BetaCacheMissUnavailable object`

        A `cache_miss_reason` for when the API can't give a diagnosis. The request itself was processed normally.

        This includes a request whose `model`, `system`, and `tools` match the previous request's but whose other prompt-affecting parameters, such as `thinking` or `tool_choice`, differ.

        See the [cache diagnostics guide](https://platform.claude.com/docs/en/build-with-claude/cache-diagnostics?sdk=http#cache-miss-reason-types) to learn what to change for each reason.

        - `type: "unavailable"`

          default: unavailable

  - `model: Model`

    The model that will complete your prompt.

    See [models](https://docs.anthropic.com/en/docs/models-overview) for additional details and options.

  - `role: "assistant"`

    Conversational role of the generated message.

    This will always be `"assistant"`.

    default: assistant

  - `stop_details: BetaStopDetails or null`

    Structured information about why model output stopped.

    This is `null` when the `stop_reason` has no additional detail to report.

    - `BetaRefusalStopDetails object`

      Structured information about a refusal.

      - `type: "refusal"`

        default: refusal

      - `category: "cyber" or "bio" or "frontier_llm" or 3 more or null`

        The policy category that triggered the refusal.

        `null` when the refusal doesn't map to a named category.

        - `"cyber"`

          The request could enable cyber harm, such as malware or exploit development. Benign cybersecurity work can also trigger this category.

        - `"bio"`

          The request could enable biological harm, such as dangerous lab methods. Beneficial life sciences work can also trigger this category.

        - `"frontier_llm"`

          The request may involve work that could speed up frontier AI development. Adjacent AI research work can also trigger this category.

        - `"reasoning_extraction"`

          The request asks the model to reproduce its internal reasoning in the response text. To get reasoning in a structured form instead, use [adaptive thinking](https://platform.claude.com/docs/en/build-with-claude/adaptive-thinking?sdk=http).

        - `"general_harms"`

          The request could be related to an area that was determined as harmful. Benign work might sometimes trigger this category.

        - `"cryptanalysis"`

          The request could help with research aimed at breaking widely used cryptography deployed in real-world systems, including legacy or deprecated schemes, or at solving the math problems that this cryptography relies on. Benign math and cybersecurity work can also trigger this category.

      - `explanation: string or null`

        Human-readable explanation of the refusal.

        This text is not guaranteed to be stable. `null` when no explanation is available for the category.

      - `fallback_credit_token: string or null`

        Opaque code that refunds the cache-miss cost when retrying this refused
        request on the fallback model. Pass it as `fallback_credit_token` on the
        retry request. Expires 5 minutes after the refusal.

        The retry is sent either with the same request body (`system`, `messages`,
        `tools`, and other render-shaping fields), or with the same body plus one
        appended `assistant` message whose content is the partial text (with any
        trailing whitespace stripped from the final text block) and paired
        server-tool blocks from this refusal — which also authorizes that
        appended turn as an assistant-prefill continuation on models that otherwise
        disallow prefill. A token minted mid-server-tool-loop whose partial content
        was continuable may only be redeemed the second way — if a same-body retry
        is rejected with a 400 saying the token must be redeemed by continuing the
        partial response, retry the second way instead. Either way: same workspace,
        same platform; a mismatch is a 400. Resending a token for an already-warm
        prefix is permitted but yields no additional credit.

        `null` when the refused model isn't eligible for a fallback credit.

      - `fallback_has_prefill_claim: boolean or null`

        Whether the accompanying `fallback_credit_token` may be redeemed with the
        appended-assistant retry form. Only set when `fallback_credit_token` is
        present.

        `true`: retry by resending the same request body plus one appended
        `assistant` message whose content is this response's `content` with any
        trailing whitespace stripped from the final text block and unpaired
        `tool_use` blocks omitted (the same appended-turn shape described on
        `fallback_credit_token`), with the token attached. `false`: retry by
        resending the original request body unchanged, with the token attached —
        the appended-assistant form is not available for this refusal (no
        continuable partial content, or the request uses `output_format` or a
        `tool_choice` that forces tool use). One exception: when the request used
        `output_format` or a forced `tool_choice` and the refusal arrived after
        server tools (including MCP connector tools) had already executed, the
        token may not be redeemable by either retry form; if the exact-body retry
        is then rejected with a 400 saying the token must be redeemed by
        continuing the partial response, discard the token and retry without it.

        Advisory: if an appended-assistant retry is rejected with a 400 despite
        `true`, fall back to resending the original request body with the token.

      - `recommended_model: string or null`

        The server's suggested retry target for this refusal. Populated when a fallback attempt could not be made (the fallback model's rate limit was exhausted, or it was overloaded); names the fallback model the caller can retry directly. Null otherwise.

      - `resumption: BetaRefusalStopDetailsResumption or null`

        Whether another model can take over the turn with a token. `null` when the request does not enable `resumption`. When it is set, `fallback_credit_token` and `fallback_has_prefill_claim` are `null`.

        - `BetaResumptionAvailableOnOtherModel object`

          This refusal has a token for another model.

          - `type: "available_on_other_model"`

            default: available_on_other_model

          - `token: string`

            Opaque token that lets another model take over the turn. Send the request again with `model` set to a permitted fallback target of the model that refused, without `fallbacks`, and with `resumption` set to `{"type": "enabled", "token": "..."}`, using this value as the token. To continue the turn, end `messages` in all of the complete blocks of the turn. To start again, send none of them. The token expires 5 minutes after the refusal.

        - `BetaResumptionUnavailable object`

          This stop has no token.

          - `type: "unavailable"`

            default: unavailable

    - `BetaPauseStopDetails object`

      The server paused the turn. The caller continues it by sending the request again with the response's content at the end of `messages` in an `assistant` message. That request also sends the token, or disables `resumption`.

      - `type: "pause_turn"`

        default: pause_turn

      - `resumption: BetaStopDetailsResumption`

        Whether this stop has a token.

        - `BetaResumptionAvailable object`

          This stop has a token.

          - `type: "available"`

            default: available

          - `token: string`

            Opaque token that continues the turn. Send the request again with the response's content at the end of `messages` in an `assistant` message, and `resumption` set to `{"type": "enabled", "token": "..."}`, using this value as the token.

            Store the token and send it back unchanged, within 24 hours. It can be far larger than the rest of the response, and its size and encoding can change.

        - `BetaResumptionUnavailable object`

          This stop has no token.

    - `BetaMaxTokensStopDetails object`

      The response reached `max_tokens`.

      - `type: "max_tokens"`

        default: max_tokens

      - `resumption: BetaStopDetailsResumption`

        Whether this stop has a token.

    - `BetaServerTimeoutStopDetails object`

      The response reached the server timeout.

      - `type: "server_timeout"`

        default: server_timeout

      - `resumption: BetaStopDetailsResumption`

        Whether this stop has a token.

    - `BetaEndTurnStopDetails object`

      The model reached a natural stopping point.

      - `type: "end_turn"`

        default: end_turn

    - `BetaToolUseStopDetails object`

      The model called one or more tools.

      - `type: "tool_use"`

        default: tool_use

    - `BetaStopSequenceStopDetails object`

      The model wrote a stop sequence.

      - `type: "stop_sequence"`

        default: stop_sequence

    - `BetaCompactionStopDetails object`

      The server compacted the conversation.

      - `type: "compaction"`

        default: compaction

    - `BetaModelContextWindowExceededStopDetails object`

      The turn filled the model's context window.

      - `type: "model_context_window_exceeded"`

        default: model_context_window_exceeded

    - `BetaSchemaEnforcementFailedStopDetails object`

      The model's output didn't match your schema.

      - `type: "schema_enforcement_failed"`

        default: schema_enforcement_failed

  - `stop_reason: BetaStopReason or null`

    The reason the response stopped.

    Possible values:

    * `"end_turn"`: The model reached a natural stopping point.
    * `"max_tokens"`: The response reached your `max_tokens` limit or the model's maximum.
    * `"stop_sequence"`: The model generated one of your `stop_sequences`.
    * `"tool_use"`: The model called one or more tools.
    * `"pause_turn"`: The API paused a long-running turn. To continue, send the response back as-is in another request.
    * `"refusal"`: Streaming classifiers intervened to handle a possible policy violation.
    * `"model_context_window_exceeded"`: The model reached its context window limit.
    * `"schema_enforcement_failed"`: The model's output didn't match the schema of your output format or strict tool. Discard the response, and don't run its tool calls.

    This value is null only in the `message_start` event of a streaming response.

    - `"end_turn"`

    - `"max_tokens"`

    - `"stop_sequence"`

    - `"tool_use"`

    - `"pause_turn"`

    - `"server_timeout"`

    - `"compaction"`

    - `"refusal"`

    - `"model_context_window_exceeded"`

    - `"schema_enforcement_failed"`

  - `stop_sequence: string or null`

    Which custom stop sequence was generated, if any.

    This value will be a non-null string if one of your custom stop sequences was generated.

  - `usage: BetaUsage`

    Billing and rate-limit usage.

    Anthropic's API bills and rate-limits by token counts, as tokens represent the underlying cost to our systems.

    Under the hood, the API transforms requests into a format suitable for the model. The model's output then goes through a parsing stage before becoming an API response. As a result, the token counts in `usage` will not match one-to-one with the exact visible content of an API request or response.

    For example, `output_tokens` will be non-zero, even for an empty string response from Claude.

    Total input tokens in a request is the summation of `input_tokens`, `cache_creation_input_tokens`, and `cache_read_input_tokens`.

    - `cache_creation: BetaCacheCreation or null`

      Breakdown of cached tokens by TTL

      - `ephemeral_1h_input_tokens: number`

        The number of input tokens used to create the 1 hour cache entry.

        default: 0, minimum: 0

      - `ephemeral_5m_input_tokens: number`

        The number of input tokens used to create the 5 minute cache entry.

        default: 0, minimum: 0

    - `cache_creation_input_tokens: number or null`

      The number of input tokens used to create the cache entry.

      minimum: 0

    - `cache_read_input_tokens: number or null`

      The number of input tokens read from the cache.

      minimum: 0

    - `fallback_credit: BetaFallbackCreditUsage or null`

      Outcome of the `fallback_credit_token` presented on this request.

      Present on every response to a non-batch request that carried a
      `fallback_credit_token`, in either redemption mode; absent otherwise (batch
      items accept and ignore the token and carry no outcome object).

      - `status: BetaFallbackCreditRedeemed or BetaFallbackCreditNotApplied`

        Whether the fallback-credit reprice was applied to this response's billing.

        A union discriminated on `type`. `redeemed`: the retry is billed as if
        the conversation had been on the retry model all along — including when the
        resulting shift is zero because there was nothing to move. `not_applied`:
        no reprice was applied; the arm's `reason` says why.

        - `BetaFallbackCreditRedeemed object`

          The reprice was applied: the retry is billed as if the conversation
          had been on the retry model all along.

          - `type: "redeemed"`

            default: redeemed

        - `BetaFallbackCreditNotApplied object`

          No reprice was applied; `reason` says why.

          - `type: "not_applied"`

            default: not_applied

          - `reason: "body_mismatch" or "continuation_excluded" or "continuation_only" or 9 more`

            Why the reprice was not applied.

            A closed enum; additions to the redemption-check vocabulary arrive as
            deliberate schema updates.

            - `"body_mismatch"`

            - `"continuation_excluded"`

            - `"continuation_only"`

            - `"expired"`

            - `"invalid_target_model"`

            - `"not_enabled"`

            - `"reprice_unavailable"`

            - `"temporarily_unavailable"`

            - `"variant_fields_present"`

            - `"wrong_organization"`

            - `"wrong_platform"`

            - `"wrong_workspace"`

          - `remove_to_redeem: optional array of string or null`

            Request fields to remove before retrying, so the retry can redeem this
            token.

            Present exactly when `reason` is `variant_fields_present` — never null,
            never an empty array; absent otherwise. Fields are named only from your own request, and only after
            the sealed variant hash matched. A served best-effort retry has already
            been billed at normal price; nothing redeems retroactively, but a corrected
            re-send inside the token's five-minute window can still redeem.

    - `inference_geo: string or null`

      The geographic region where inference was performed for this request.

    - `input_tokens: number`

      The number of input tokens which were used.

      minimum: 0

    - `iterations: BetaIterationsUsage or null`

      Per-iteration token usage breakdown.

      Each entry represents one sampling iteration, with its own input/output token counts and cache statistics, discriminated by `type`. For `message` entries (model sampling iterations, such as the turns of a server-side tool use loop), this allows you to:

      - Calculate the context window size from the last `message` entry
      - Understand token accumulation across server-side tool use loops

      A `compaction` entry reports the token usage of the compaction operation itself — the server-side request that summarizes the context being closed — NOT the size of the context that was compacted away, and its token counts can be much smaller than that closed context (for example, a compaction that closes a ~200k-token context can report only a few thousand tokens). Do not derive the context window size from a `compaction` entry, even when it is the last entry. A `compaction` entry's tokens are not included in the top-level `usage` fields. When an input-token trigger is in effect (the default — 150,000 tokens unless configured otherwise), each `compaction` entry closes a context that had reached at least that threshold, though the context can exceed it by the final iteration's output and tool results.

      - `BetaMessageIterationUsage object`

        Token usage for a sampling iteration.

        - `type: "message"`

          Usage for a sampling iteration

          default: message

        - `cache_creation: BetaCacheCreation or null`

          Breakdown of cached tokens by TTL

        - `cache_creation_input_tokens: number`

          The number of input tokens used to create the cache entry.

          default: 0, minimum: 0

        - `cache_read_input_tokens: number`

          The number of input tokens read from the cache.

          default: 0, minimum: 0

        - `input_tokens: number`

          The number of input tokens which were used.

          minimum: 0

        - `model: Model or null`

          The model that will complete your prompt.

          See [models](https://docs.anthropic.com/en/docs/models-overview) for additional details and options.

        - `output_tokens: number`

          The number of output tokens which were used.

          minimum: 0

      - `BetaCompactionIterationUsage object`

        Token usage for a compaction iteration.

        - `type: "compaction"`

          Usage for a compaction iteration

          default: compaction

        - `cache_creation: BetaCacheCreation or null`

          Breakdown of cached tokens by TTL

        - `cache_creation_input_tokens: number`

          The number of input tokens used to create the cache entry.

          default: 0, minimum: 0

        - `cache_read_input_tokens: number`

          The number of input tokens read from the cache.

          default: 0, minimum: 0

        - `input_tokens: number`

          The number of input tokens which were used.

          minimum: 0

        - `output_tokens: number`

          The number of output tokens which were used.

          minimum: 0

      - `BetaAdvisorMessageIterationUsage object`

        Token usage for an advisor sub-inference iteration.

        - `type: "advisor_message"`

          Usage for an advisor sub-inference iteration

          default: advisor_message

        - `cache_creation: BetaCacheCreation or null`

          Breakdown of cached tokens by TTL

        - `cache_creation_input_tokens: number`

          The number of input tokens used to create the cache entry.

          default: 0, minimum: 0

        - `cache_read_input_tokens: number`

          The number of input tokens read from the cache.

          default: 0, minimum: 0

        - `input_tokens: number`

          The number of input tokens which were used.

          minimum: 0

        - `model: Model`

          The model that will complete your prompt.

          See [models](https://docs.anthropic.com/en/docs/models-overview) for additional details and options.

        - `output_tokens: number`

          The number of output tokens which were used.

          minimum: 0

      - `BetaFallbackMessageIterationUsage object`

        Token usage for the fallback-model attempt of a server-side fallback request.

        The terminal entry of a fallback-served turn: when a fallback hop's
        output is the returned message, the entry for the iteration that
        completed it carries this type in place of `message`. A declined hop
        and the serving hop's earlier tool-loop iterations produce `message`
        entries. Whether a fallback model served the response is signalled by
        the presence of this entry in `usage.iterations`.

        - `type: "fallback_message"`

          Usage for the fallback-model attempt that served the response

          default: fallback_message

        - `cache_creation: BetaCacheCreation or null`

          Breakdown of cached tokens by TTL

        - `cache_creation_input_tokens: number`

          The number of input tokens used to create the cache entry.

          default: 0, minimum: 0

        - `cache_read_input_tokens: number`

          The number of input tokens read from the cache.

          default: 0, minimum: 0

        - `input_tokens: number`

          The number of input tokens which were used.

          minimum: 0

        - `model: Model`

          The model that will complete your prompt.

          See [models](https://docs.anthropic.com/en/docs/models-overview) for additional details and options.

        - `output_tokens: number`

          The number of output tokens which were used.

          minimum: 0

    - `output_tokens: number`

      The number of output tokens which were used.

      minimum: 0

    - `output_tokens_details: BetaOutputTokensDetails or null`

      Breakdown of output tokens by category.

      `output_tokens` remains the inclusive, authoritative total used for billing.
      This object provides a read-only decomposition for observability — for example,
      how many of the billed output tokens were spent on internal reasoning that may
      have been summarized before being returned to you.

      - `thinking_tokens: number`

        Number of output tokens the model generated as internal reasoning, including
        the thinking-block delimiter tokens.

        Reflects the raw reasoning the model produced, not the (possibly shorter)
        summarized thinking text returned in the response body. It may differ from the model's exact
        generation count by a small number of tokens. Always ≤ `output_tokens`;
        `output_tokens - thinking_tokens` approximates the non-reasoning output.

        default: 0, minimum: 0

    - `server_tool_use: BetaServerToolUsage or null`

      The number of server tool requests.

      - `web_fetch_requests: number`

        The number of web fetch tool requests.

        default: 0, minimum: 0

      - `web_search_requests: number`

        The number of web search tool requests.

        default: 0, minimum: 0

    - `service_tier: "standard" or "priority" or "batch" or null`

      If the request used the priority, standard, or batch tier.

      - `"standard"`

      - `"priority"`

      - `"batch"`

    - `speed: "standard" or "fast" or null`

      The inference speed mode used for this request.

      - `"standard"`

      - `"fast"`

  - `incomplete_content: optional array of BetaIncompleteContentBlock`

    The block that was left out of `content` because the response stopped before the block finished. `[]` when no block was left out or the block is not shown, and in `message_start`: a streaming client builds the list from the block that closes with `incomplete: true`. Do not send an item back in a request.

    - `BetaIncompleteTextBlock object`

      - `type: "incomplete_text"`

        default: incomplete_text

      - `citations: array of BetaTextCitation or null`

        - `BetaCitationCharLocation object`

        - `BetaCitationPageLocation object`

        - `BetaCitationContentBlockLocation object`

        - `BetaCitationsWebSearchResultLocation object`

        - `BetaCitationSearchResultLocation object`

      - `text: string`

    - `BetaIncompleteThinkingBlock object`

      - `type: "incomplete_thinking"`

        default: incomplete_thinking

      - `thinking: string`

    - `BetaIncompleteToolUseBlock object`

      - `type: "incomplete_tool_use"`

        default: incomplete_tool_use

      - `name: string`

      - `partial_json: string`

        The input so far. It can be empty, and it can be invalid JSON.

      - `tool_use_id: string`

      - `toolset_name: string or null`

      - `caller: optional BetaToolUseCaller`

        Which party invoked the tool call: the model directly, or a server tool on its behalf.

        - `BetaDirectCaller object`

          Tool invocation directly from the model.

        - `BetaServerToolCaller object`

          Tool invocation generated by a server-side tool.

        - `BetaServerToolCaller20260120 object`

    - `BetaIncompleteServerToolUseBlock object`

      - `type: "incomplete_server_tool_use"`

        default: incomplete_server_tool_use

      - `name: string`

      - `partial_json: string`

        The input so far. It can be empty, and it can be invalid JSON.

      - `tool_use_id: string`

      - `caller: optional BetaToolUseCaller`

        Which party invoked the tool call: the model directly, or a server tool on its behalf.

    - `BetaIncompleteMCPToolUseBlock object`

      - `type: "incomplete_mcp_tool_use"`

        default: incomplete_mcp_tool_use

      - `name: string`

      - `partial_json: string`

        The input so far. It can be empty, and it can be invalid JSON.

      - `server_name: string`

      - `tool_use_id: string`

  - `input_transformations: optional array of BetaInputTransformation or null`

    Changes the API made to the request's input before showing it to the model,
    and blocks that failed a binding check but were left unchanged: one entry per
    block, in request order. Two entry types today. `thinking_dropped` — a
    `thinking`, `redacted_thinking` or `connector_text` block from the request's
    `messages` that was removed from the prompt instead of being shown to the
    model because it failed a binding check. `thinking_mismatch_allowed` — a
    `thinking` or `redacted_thinking` block that failed the conversation check
    (the conversation before it differs from the one it was created in, or it
    carries no record of one on a model that requires it) and was shown to the
    model all the same, because that check is not enforced for this request.
    More entry types may be added over time; ignore types you do not recognize.

    Requires `anthropic-beta: thinking-binding-controls-2026-08-01`. With this
    header, models that support extended thinking always return this array, even
    if it's empty (`[]`). Without the header, the API can still remove blocks but
    won't report them. Removed blocks don't count toward `usage.input_tokens`;
    blocks left in place do. When streaming, the array arrives in `message_start`.
    If a `message_delta` event sends the array again, use the last copy. After a
    mid-stream server-side model fallback, that copy lists the entries for the
    model that served the response.

    - `BetaThinkingDroppedInputTransformation object`

      - `type: "thinking_dropped"`

        Always `thinking_dropped` for this entry type.

        default: thinking_dropped

      - `path: string`

        Where the removed block was in your request, as `messages.{i}.content.{j}`:
        `i` indexes the `messages` array you sent and `j` that message's `content`
        array — the same form error messages use.

      - `reason: "model_binding_mismatch" or "prefix_binding_mismatch" or "organization_binding_mismatch" or "end_user_binding_mismatch"`

        Which binding check removed the block: `model_binding_mismatch` — it was
        created by a model whose reasoning the requested model may not read;
        `prefix_binding_mismatch` — the conversation before it differs from the
        conversation it was created in (the rest of that turn's consecutive thinking
        blocks are removed with it, each with this reason);
        `organization_binding_mismatch` — it was created under a different
        organization (an Anthropic organization, AWS account or Google Cloud project)
        and this organization is not one of its additional organizations;
        `end_user_binding_mismatch` — it was created for a different end user, or
        was removed by the consumer-organization binding. A block that would fail
        several checks reports one reason, in this order of precedence:
        `organization_binding_mismatch`, `end_user_binding_mismatch`,
        `model_binding_mismatch`, `prefix_binding_mismatch`.

        - `"model_binding_mismatch"`

        - `"prefix_binding_mismatch"`

        - `"organization_binding_mismatch"`

        - `"end_user_binding_mismatch"`

    - `BetaThinkingMismatchAllowedInputTransformation object`

      - `type: "thinking_mismatch_allowed"`

        Always `thinking_mismatch_allowed` for this entry type.

        default: thinking_mismatch_allowed

      - `path: string`

        Where the block is in your request, as `messages.{i}.content.{j}`:
        `i` indexes the `messages` array you sent and `j` that message's `content`
        array — the same form error messages use.

      - `reason: "model_binding_mismatch" or "prefix_binding_mismatch" or "organization_binding_mismatch" or "end_user_binding_mismatch"`

        Which binding check the block failed; the block was shown to the model all
        the same. Always `prefix_binding_mismatch` today — the conversation before
        the block differs from the conversation it was created in, or the block
        carries no record of one on a model that requires it. Were the check
        enforced for this request, the block would have been removed or the request
        rejected (`thinking.block_binding.prefix_mismatch_behavior`). A removal also
        takes the rest of that turn's consecutive thinking blocks, whereas here each
        block is checked on its own, so `thinking_mismatch_allowed` entries are a
        lower bound on what enforcement would remove.

        - `"model_binding_mismatch"`

        - `"prefix_binding_mismatch"`

        - `"organization_binding_mismatch"`

        - `"end_user_binding_mismatch"`

- `BetaRawMessageStreamEvent = BetaRawMessageStartEvent or BetaRawMessageDeltaEvent or BetaRawMessageStopEvent or 3 more`

  - `BetaRawMessageStartEvent object`

    - `type: "message_start"`

      default: message_start

    - `message: BetaMessage`

  - `BetaRawMessageDeltaEvent object`

    - `type: "message_delta"`

      default: message_delta

    - `context_management: BetaContextManagementResponse or null`

      Information about context management strategies applied during the request

    - `delta: object`

      - `container: BetaContainer or null`

        Information about the container used in this request.

        This will be non-null if a container tool (e.g. code execution) was used.

      - `stop_details: BetaStopDetails or null`

        Structured information about why model output stopped.

        This is `null` when the `stop_reason` has no additional detail to report.

      - `stop_reason: BetaStopReason or null`

      - `stop_sequence: string or null`

    - `usage: BetaMessageDeltaUsage`

      Billing and rate-limit usage.

      Anthropic's API bills and rate-limits by token counts, as tokens represent the underlying cost to our systems.

      Under the hood, the API transforms requests into a format suitable for the model. The model's output then goes through a parsing stage before becoming an API response. As a result, the token counts in `usage` will not match one-to-one with the exact visible content of an API request or response.

      For example, `output_tokens` will be non-zero, even for an empty string response from Claude.

      Total input tokens in a request is the summation of `input_tokens`, `cache_creation_input_tokens`, and `cache_read_input_tokens`.

      - `cache_creation_input_tokens: number or null`

        The cumulative number of input tokens used to create the cache entry.

        minimum: 0

      - `cache_read_input_tokens: number or null`

        The cumulative number of input tokens read from the cache.

        minimum: 0

      - `fallback_credit: BetaFallbackCreditUsage or null`

        Outcome of the `fallback_credit_token` presented on this request.

        Present on every response to a non-batch request that carried a
        `fallback_credit_token`, in either redemption mode; absent otherwise (batch
        items accept and ignore the token and carry no outcome object).

      - `input_tokens: number or null`

        The cumulative number of input tokens which were used.

        minimum: 0

      - `iterations: BetaIterationsUsage or null`

        Per-iteration token usage breakdown.

        Each entry represents one sampling iteration, with its own input/output token counts and cache statistics, discriminated by `type`. For `message` entries (model sampling iterations, such as the turns of a server-side tool use loop), this allows you to:

        - Calculate the context window size from the last `message` entry
        - Understand token accumulation across server-side tool use loops

        A `compaction` entry reports the token usage of the compaction operation itself — the server-side request that summarizes the context being closed — NOT the size of the context that was compacted away, and its token counts can be much smaller than that closed context (for example, a compaction that closes a ~200k-token context can report only a few thousand tokens). Do not derive the context window size from a `compaction` entry, even when it is the last entry. A `compaction` entry's tokens are not included in the top-level `usage` fields. When an input-token trigger is in effect (the default — 150,000 tokens unless configured otherwise), each `compaction` entry closes a context that had reached at least that threshold, though the context can exceed it by the final iteration's output and tool results.

      - `output_tokens: number`

        The cumulative number of output tokens which were used.

      - `output_tokens_details: BetaOutputTokensDetails or null`

        Breakdown of output tokens by category.

        `output_tokens` remains the inclusive, authoritative total used for billing.
        This object provides a read-only decomposition for observability — for example,
        how many of the billed output tokens were spent on internal reasoning that may
        have been summarized before being returned to you.

      - `server_tool_use: BetaServerToolUsage or null`

        The number of server tool requests.

    - `input_transformations: optional array of BetaInputTransformation or null`

      Changes the API made to the request's input before showing it to the model,
      and blocks that failed a binding check but were left unchanged: one entry per
      block, in request order. Two entry types today. `thinking_dropped` — a
      `thinking`, `redacted_thinking` or `connector_text` block from the request's
      `messages` that was removed from the prompt instead of being shown to the
      model because it failed a binding check. `thinking_mismatch_allowed` — a
      `thinking` or `redacted_thinking` block that failed the conversation check
      (the conversation before it differs from the one it was created in, or it
      carries no record of one on a model that requires it) and was shown to the
      model all the same, because that check is not enforced for this request.
      More entry types may be added over time; ignore types you do not recognize.

      Requires `anthropic-beta: thinking-binding-controls-2026-08-01`. With this
      header, models that support extended thinking always return this array, even
      if it's empty (`[]`). Without the header, the API can still remove blocks but
      won't report them. Removed blocks don't count toward `usage.input_tokens`;
      blocks left in place do. When streaming, the array arrives in `message_start`.
      If a `message_delta` event sends the array again, use the last copy. After a
      mid-stream server-side model fallback, that copy lists the entries for the
      model that served the response.

      - `BetaThinkingDroppedInputTransformation object`

      - `BetaThinkingMismatchAllowedInputTransformation object`

  - `BetaRawMessageStopEvent object`

    - `type: "message_stop"`

      default: message_stop

  - `BetaRawContentBlockStartEvent object`

    - `type: "content_block_start"`

      default: content_block_start

    - `content_block: BetaTextBlock or BetaThinkingBlock or BetaRedactedThinkingBlock or 15 more`

      - `BetaTextBlock object`

      - `BetaThinkingBlock object`

      - `BetaRedactedThinkingBlock object`

      - `BetaToolUseBlock object`

      - `BetaServerToolUseBlock object`

      - `BetaWebSearchToolResultBlock object`

      - `BetaWebFetchToolResultBlock object`

      - `BetaAdvisorToolResultBlock object`

      - `BetaCodeExecutionToolResultBlock object`

      - `BetaBashCodeExecutionToolResultBlock object`

      - `BetaTextEditorCodeExecutionToolResultBlock object`

      - `BetaToolSearchToolResultBlock object`

      - `BetaMCPToolUseBlock object`

      - `BetaMCPToolResultBlock object`

      - `BetaContainerUploadBlock object`

        Response model for a file uploaded to the container.

      - `BetaCompactionBlock object`

        A summary that stands in for the messages it summarizes.

        A block that carries a `signature` (the compact-2026-09-04 beta) never has
        null content. A block without a `signature` has null content when no
        summary was produced. A block with null content can be sent back as
        returned, and the server ignores it.

      - `BetaFallbackBlock object`

        Marks the point in `content` where one model's output gives way to the next.

        One block appears per hop where a preceding model actually ran this turn and
        declined. A turn where no preceding model ran and declined has no such
        boundary and carries no block — the signal for whether a fallback model
        served the response is the presence of a `fallback_message` entry in
        `usage.iterations`, not this block.

        The block is treated like a server-tool content block for streaming: it
        arrives via the standard `content_block_start` / `content_block_stop`
        pair and carries no deltas.

      - `BetaMCPToolListingBlock object`

        The tool listing the server fetched from an MCP server while producing
        this response. Send the assistant message back unchanged, this block
        included, so later requests use this listing instead of asking the MCP
        server again.

    - `index: number`

  - `BetaRawContentBlockDeltaEvent object`

    - `type: "content_block_delta"`

      default: content_block_delta

    - `delta: BetaRawContentBlockDelta`

      - `BetaTextDelta object`

        - `type: "text_delta"`

          default: text_delta

        - `text: string`

      - `BetaInputJSONDelta object`

        - `type: "input_json_delta"`

          default: input_json_delta

        - `partial_json: string`

      - `BetaCitationsDelta object`

        - `type: "citations_delta"`

          default: citations_delta

        - `citation: BetaCitationCharLocation or BetaCitationPageLocation or BetaCitationContentBlockLocation or 2 more`

          - `BetaCitationCharLocation object`

          - `BetaCitationPageLocation object`

          - `BetaCitationContentBlockLocation object`

          - `BetaCitationsWebSearchResultLocation object`

          - `BetaCitationSearchResultLocation object`

      - `BetaThinkingDelta object`

        - `type: "thinking_delta"`

          default: thinking_delta

        - `estimated_tokens: number or null`

          Estimated number of thinking tokens generated since the previous count in this response. Sum the values across the response's `thinking_delta` events for a progress indicator. Present whenever the `thinking-token-count-2026-05-13` beta is set; `null` unless thinking text is being withheld (for example, when `thinking.display` is `"omitted"`) and a count is due. Each count is a non-negative multiple of a fixed quantum and the cadence is rate-limited, so this is a deliberately lossy display hint, not a billable count; `usage.output_tokens` remains authoritative.

        - `thinking: string`

          The incremental `thinking` text for this content block. Concatenate the `thinking` values of successive `thinking_delta` events to assemble the block's full `thinking` value.

      - `BetaSignatureDelta object`

        - `type: "signature_delta"`

          default: signature_delta

        - `signature: string`

          The `signature` for this thinking block: an opaque value used to verify that the block was generated by Claude when it is passed back to the API. Delivered in a `signature_delta` event just before the block's `content_block_stop` event.

      - `BetaCompactionContentBlockDelta object`

        - `type: "compaction_delta"`

          default: compaction_delta

        - `content: string or null`

        - `encrypted_content: string or null`

          Opaque metadata from prior compaction, to be round-tripped verbatim

    - `index: number`

    - `replayed: optional boolean`

      `true` when the response that returned the token already showed this output.

  - `BetaRawContentBlockStopEvent object`

    - `type: "content_block_stop"`

      default: content_block_stop

    - `index: number`

    - `incomplete: optional boolean`

      `true` when the block is left out of `content`, because the response stopped or a fallback model took over before the block was complete. A `fallback` block that follows has the same `index`. Do not run an incomplete `tool_use` block, or parse the input of an incomplete `tool_use`, `server_tool_use` or `mcp_tool_use` block. `false` when the block is in `content`.

### Errors

Any method can also return the general [HTTP errors](https://platform.claude.com/docs/en/api/errors?sdk=http).

Each code below is the value of `error.details.error_code` in the response body.

On a streaming call, the errors listed below apply when the API rejects the request before the stream starts. Once the stream has started, the response status is already 200, so a later error comes through the stream, with no status of its own. To identify it, use `error.details.error_code` if the error has one, and `error.type` if not.

- `access_transparency_not_approved` (HTTP status 400)

  Access Transparency applies to this request, and Anthropic has not approved Access Transparency for the request's user profile or, if there is none, for the organization. Use an approved user profile, use a workspace without Access Transparency if your organization has one, or contact Anthropic support.

- `available_tools_limit_exceeded` (HTTP status 400)

  The tools available after a message exceed a limit on their number or their size.

- `claude_code_key_creator_not_member` (HTTP status 400)

  The API key belongs to the Claude Code workspace, and the user who created it is no longer a member of the organization or of that workspace.

- `claude_code_version_too_old` (HTTP status 400)

  The request comes from a Claude Code version older than the minimum that the requested model or the organization requires. Update Claude Code, then retry.

- `cmek_key_disabled` (HTTP status 400)

  The workspace's customer-managed encryption key is disabled or revoked. Re-enable the key, then retry.

- `cmek_key_network_blocked` (HTTP status 400)

  The key management service's network access controls blocked the request to the workspace's customer-managed encryption key. The key itself may be healthy.

- `cmek_not_approved` (HTTP status 400)

  Anthropic has not approved customer-managed encryption keys for the organization, project or user profile this request applies to, or has paused or withdrawn its approval. If you did not expect this, contact Anthropic.

- `compaction_block_ambiguous` (HTTP status 400)

  `messages` holds more than one `compaction` block with content. Send only the block the conversation returned last.

- `compaction_block_misplaced` (HTTP status 400)

  The `compaction` block is not the first block of the conversation, or is in a `system` message.

- `compaction_content_mismatch` (HTTP status 400)

  The `compaction` block's `content` differs from the text its `signature` recorded.

- `compaction_incomplete_turn` (HTTP status 400)

  The compaction request ends on an `assistant` turn that is not finished.

- `compaction_nothing_to_summarize` (HTTP status 400)

  `messages` holds no `user` or `assistant` content to summarize or adopt.

- `compaction_signature_invalid` (HTTP status 400)

  The `compaction` block's `signature` does not verify.

- `compaction_too_many_tool_references` (HTTP status 400)

  The conversation references more distinct tools than a `compaction` block can record.

- `compaction_tool_changes_mismatch` (HTTP status 400)

  The `compaction` block's `tool_changes` differs from what was returned with the block.

- `document_text_limit_exceeded` (HTTP status 400)

  The request's PDFs hold too much text, or its cited documents and web search results could be split into too many sentences. Send less text.

- `domain_not_allowed` (HTTP status 400)

  The `allowed_domains` list for a web search or web fetch tool includes a domain that these tools aren't allowed to use for this request. Remove the entries listed in this error's `domains` field from `allowed_domains`, then retry.

- `human_review_exemption_not_approved` (HTTP status 400)

  Human review is off for this request, and Anthropic has not approved that for the user profile the request names or, if none is named or attached to the workspace, for the organization. Name an approved user profile, use a workspace with human review on, or contact Anthropic support.

- `image_dimensions_too_large` (HTTP status 400)

  The longest side of one or more images in the request exceeds the image size limit. Scale each image in `paths` so that neither side exceeds `max_side_length_pixels`, or remove it, then retry.

- `inference_geo_required` (HTTP status 400)

  The request sets no `inference_geo`, and its workspace has no default inference geo that the request can use. Set `inference_geo` on the request, or set the workspace's default.

- `mcp_server_name_invalid` (HTTP status 400)

  The model does not accept the name of an MCP server that the request names, in `mcp_servers` or in an `mcp_tool_use` block. Rename the server everywhere the request names it, then retry.

- `media_download_failed` (HTTP status 400)

  One or more images or documents in the request could not be downloaded from their URLs, and trying again is not expected to help. Fix the URL of each block in `paths`, send its content another way, or remove it, then retry.

- `media_processing_failed` (HTTP status 400)

  The content of one or more images or documents in the request is corrupt, is not the kind of file that the block takes, or cannot be rendered. Replace or remove each block in `paths`, then retry. Token counting stops at the first PDF that fails, and then lists only that block.

- `organization_on_hold` (HTTP status 400)

  Anthropic has disabled the organization for trust and safety reasons. An organization disabled for any other reason, such as billing, does not get this code. `appeal_url`, when present, is where the organization can appeal.

- `organization_url_fetch_disabled` (HTTP status 400)

  Anthropic has turned off URL image and document sources, the `web_fetch` tool and `mcp_servers` for the organization, so the request cannot use them.

- `request_body_encoding_invalid` (HTTP status 400)

  The request body is not valid for its `Content-Encoding`.

- `request_body_encoding_unsupported` (HTTP status 400)

  The request's `Content-Encoding` is not supported.

- `request_json_values_limit_exceeded` (HTTP status 400)

  The request body holds more JSON values than the limit. Each string, number, boolean, null, array and object counts, at any depth; object keys do not. Send a request with fewer values.

- `resumption_request_changed` (HTTP status 400)

  The request differs from the paused request in a field that it must keep, or the blocks you appended are not the complete blocks returned before the pause. The message names the first field that differs. Send the same value, or the complete blocks.

- `resumption_token_invalid` (HTTP status 400)

  `resumption.token` is malformed or was not issued by Anthropic. Send the token from the paused response, unchanged.

- `resumption_token_required` (HTTP status 400)

  With `resumption` enabled, only a token can continue this response. Send the token from the paused response. If it has no token, start a new turn or disable `resumption`.

- `resumption_token_unusable` (HTTP status 400)

  The request could not continue from `resumption.token`. To start a new turn, remove the token and the blocks you appended, or on a Thread, create a new Thread.

- `storage_not_approved` (HTTP status 400)

  Anthropic has not approved keeping data in a customer-owned storage bucket for the organization, project or user profile this request applies to, or has paused or withdrawn its approval. If you did not expect this, contact Anthropic.

- `thread_already_continued` (HTTP status 400)

  The response that `previous_message_id` names has already been continued, and each response can be continued only once. Continue from the Thread's most recent response `id`.

- `thread_continue_in_flight` (HTTP status 400)

  Another request is still continuing from the same `previous_message_id`. Wait for it to complete and continue from its response `id`, or replay the full conversation with `thread: {"type": "create"}`.

- `thread_fingerprint_mismatch` (HTTP status 400)

  A field that must stay the same across a Thread's turns differs from the value stored with the Thread; the message names each such field. Send the stored values, or replay the full conversation with `thread: {"type": "create"}` to change them.

- `thread_unsupported_request` (HTTP status 400)

  The request combines `thread` with a request field or an organization setting that Threads do not support; `unsupported`, when present, names it. Send the full conversation without `thread`, or change that field.

- `tool_name_conflict` (HTTP status 400)

  A tool made available in `messages` takes a name that an available tool of another kind, or of another MCP server, already holds.

- `tool_reference_unresolved` (HTTP status 400)

  A tool change or MCP tool listing references a tool or MCP server that is not defined at that position in the conversation.

- `user_profile_required` (HTTP status 400)

  The request sets `billing_policy.bill_to` to `"user_profile"` but names no user profile. Name the profile to bill in the `anthropic-user-profile-id` header.

- `linked_organization_billing_unavailable` (HTTP status 402)

  Anthropic cannot currently bill the organization linked to the request's user profile, for a reason that lies with that organization's own account. The response does not say what the reason is.

- `linked_organization_spend_limit_reached` (HTTP status 402)

  The organization linked to the request's user profile has reached a spend limit that it set, or lacks credit for the request. The response does not say which applies.

- `linked_billing_required` (HTTP status 403)

  The organization can only send requests that are billed to a customer through Linked billing. This request doesn't bill a user profile, or it bills one that's linked to the organization itself. Set `billing_policy.bill_to` to `"user_profile"` and name the customer's user profile in the `anthropic-user-profile-id` header.

- `organization_mcp_servers_disabled` (HTTP status 403)

  An admin of the organization has turned off MCP servers in the Console, so the request cannot use `mcp_servers`.

- `organization_media_urls_disabled` (HTTP status 403)

  An admin of the organization has turned off URL sources in the Console, so the request cannot give an image or document by URL.

- `permission_not_held` (HTTP status 403)

  The user or service account that the request acts for doesn't have a permission that the request needs. An organization admin can give them a role that includes it.

- `user_profile_billing_not_authorized` (HTTP status 403)

  The customer that the request's user profile represents has not authorized the caller to bill them, or the authorization that the request's credential uses has ended. The response does not say which applies.

- `user_profile_not_billable` (HTTP status 403)

  The request's user profile cannot be billed. The response gives no more specific error code and does not say what the reason is.

- `thread_not_found` (HTTP status 404)

  No usable Thread state was found for `previous_message_id`. Replay the full conversation with `thread: {"type": "create"}` to start a new Thread.

- `skill_read_blocked_undecryptable` (HTTP status 409)

  A custom skill the request names is stored under an encryption key state the workspace cannot currently decrypt.

- `request_body_too_large_after_decoding` (HTTP status 413)

  The compressed request body exceeds the request size limit once decoded.

- `contract_spend_limit_reached` (HTTP status 429)

  The organization has reached the spend limit of its contract.

- `enforced_spend_limit_reached` (HTTP status 429)

  The organization has crossed the monthly API usage threshold of its API tier.

- `ramp_limit_exceeded` (HTTP status 429)

  The request would exceed a ramp limit, which caps how fast usage can grow. Retry after the time in the `retry-after` header.

- `schema_compilation_rate_limit_exceeded` (HTTP status 429)

  The request's JSON schemas can't be compiled now, usually because the organization reached its schema compilation limit. Retry after the time in the `retry-after` header.

- `authorization_check_inconclusive` (HTTP status 503)

  A required authorization check could not be completed for this request, and retrying will not help. Contact Anthropic support.

- `authorization_check_unavailable` (HTTP status 503)

  One of the organization's approvals from Anthropic could not be read right now, so nothing was done. Retry, after the `Retry-After` delay if the response gives one.

- `cmek_key_unreachable` (HTTP status 503)

  The workspace's customer-managed encryption key could not be reached. Retry the request; if this continues, check that the key is available in your key management service, or contact Anthropic support.

- `storage_not_ready` (HTTP status 503)

  This workspace's storage isn't ready. Try again in a minute. If it still isn't ready after 10 minutes, check its status under Storage destinations in the Claude Console, then contact your Anthropic account team.

- `compaction_unavailable` (HTTP status 529)

  The compaction could not be completed for a transient server reason. Retry the request.

- `resumption_token_check_unavailable` (HTTP status 529)

  The server cannot check `resumption.token`, for a temporary reason. The token stays usable. Send the same request again.

### Example

```bash
curl https://api.anthropic.com/v1/messages \
    -H 'Content-Type: application/json' \
    -H 'anthropic-version: 2026-10-21' \
    -H "Authorization: Bearer $ANTHROPIC_API_KEY" \
    --max-time 600 \
    -d '{
          "max_tokens": 1024,
          "messages": [
            {
              "content": "Hello, world",
              "role": "user"
            }
          ],
          "model": "claude-opus-5-5",
          "stream": false,
          "system": [
            {
              "text": "Today'\''s date is 2024-06-01.",
              "type": "text"
            }
          ],
          "thinking": {
            "type": "adaptive"
          },
          "tools": [
            {
              "input_schema": {
                "type": "object",
                "properties": {
                  "location": {
                    "description": "The city and state, e.g. San Francisco, CA",
                    "type": "string"
                  },
                  "unit": {
                    "description": "Unit for the output - one of (celsius, fahrenheit)",
                    "type": "string"
                  }
                },
                "required": [
                  "location"
                ]
              },
              "name": "name"
            }
          ]
        }'
```

#### Response (200)

```json
{
  "id": "msg_013Zva2CMHLNnXjNJJKqJ2EF",
  "container": {
    "id": "container_011CpZohnwH4vuy7gazohgSP",
    "expires_at": "2019-12-27T18:11:19.117Z",
    "skills": [
      {
        "skill_id": "pdf",
        "type": "anthropic",
        "version": "latest"
      }
    ]
  },
  "content": [
    {
      "citations": null,
      "text": "Hi! My name is Claude.",
      "type": "text"
    }
  ],
  "context_management": {
    "applied_edits": [
      {
        "cleared_input_tokens": 0,
        "cleared_tool_uses": 0,
        "type": "clear_tool_uses_20250919"
      }
    ]
  },
  "diagnostics": null,
  "model": "claude-opus-5-5",
  "role": "assistant",
  "stop_details": null,
  "stop_reason": "end_turn",
  "stop_sequence": null,
  "type": "message",
  "usage": {
    "cache_creation": {
      "ephemeral_1h_input_tokens": 0,
      "ephemeral_5m_input_tokens": 0
    },
    "cache_creation_input_tokens": 2051,
    "cache_read_input_tokens": 2051,
    "fallback_credit": {
      "status": {
        "type": "redeemed"
      }
    },
    "inference_geo": "global",
    "input_tokens": 2095,
    "iterations": [
      {
        "cache_creation": {
          "ephemeral_1h_input_tokens": 0,
          "ephemeral_5m_input_tokens": 0
        },
        "cache_creation_input_tokens": 0,
        "cache_read_input_tokens": 0,
        "input_tokens": 0,
        "model": "claude-opus-5-6",
        "output_tokens": 0,
        "type": "message"
      }
    ],
    "output_tokens": 503,
    "output_tokens_details": {
      "thinking_tokens": 0
    },
    "server_tool_use": {
      "web_fetch_requests": 2,
      "web_search_requests": 0
    },
    "service_tier": "standard",
    "speed": "standard"
  },
  "incomplete_content": [
    {
      "citations": [
        {
          "cited_text": "The grass is green. The sky is blue.",
          "document_index": 0,
          "document_title": "My Document",
          "end_char_index": 36,
          "file_id": "file_011CNha8iCJcU1wXNR6q4V8w",
          "start_char_index": 0,
          "type": "char_location"
        }
      ],
      "text": "text",
      "type": "incomplete_text"
    }
  ],
  "input_transformations": []
}
```

### Example (Amazon Bedrock)

```bash
curl https://bedrock-mantle.$AWS_REGION.api.aws/anthropic/v1/messages \
    -H 'Content-Type: application/json' \
    -H 'anthropic-version: 2026-10-21' \
    --aws-sigv4 "aws:amz:$AWS_REGION:bedrock-mantle" \
    --user "$AWS_ACCESS_KEY_ID:$AWS_SECRET_ACCESS_KEY" \
    -H "x-amz-security-token: $AWS_SESSION_TOKEN" \
    --max-time 600 \
    -d '{
          "max_tokens": 1024,
          "messages": [
            {
              "content": "Hello, world",
              "role": "user"
            }
          ],
          "model": "anthropic.claude-opus-5-5",
          "stream": false,
          "system": [
            {
              "text": "Today'\''s date is 2024-06-01.",
              "type": "text"
            }
          ],
          "thinking": {
            "type": "adaptive"
          },
          "tools": [
            {
              "input_schema": {
                "type": "object",
                "properties": {
                  "location": {
                    "description": "The city and state, e.g. San Francisco, CA",
                    "type": "string"
                  },
                  "unit": {
                    "description": "Unit for the output - one of (celsius, fahrenheit)",
                    "type": "string"
                  }
                },
                "required": [
                  "location"
                ]
              },
              "name": "name"
            }
          ]
        }'
```

### Example (Claude Platform on AWS)

```bash
curl https://aws-external-anthropic.$AWS_REGION.api.aws/v1/messages \
    -H 'Content-Type: application/json' \
    -H 'anthropic-version: 2026-10-21' \
    --aws-sigv4 "aws:amz:$AWS_REGION:aws-external-anthropic" \
    --user "$AWS_ACCESS_KEY_ID:$AWS_SECRET_ACCESS_KEY" \
    -H "x-amz-security-token: $AWS_SESSION_TOKEN" \
    -H "anthropic-workspace-id: $ANTHROPIC_AWS_WORKSPACE_ID" \
    --max-time 600 \
    -d '{
          "max_tokens": 1024,
          "messages": [
            {
              "content": "Hello, world",
              "role": "user"
            }
          ],
          "model": "claude-opus-5-5",
          "stream": false,
          "system": [
            {
              "text": "Today'\''s date is 2024-06-01.",
              "type": "text"
            }
          ],
          "thinking": {
            "type": "adaptive"
          },
          "tools": [
            {
              "input_schema": {
                "type": "object",
                "properties": {
                  "location": {
                    "description": "The city and state, e.g. San Francisco, CA",
                    "type": "string"
                  },
                  "unit": {
                    "description": "Unit for the output - one of (celsius, fahrenheit)",
                    "type": "string"
                  }
                },
                "required": [
                  "location"
                ]
              },
              "name": "name"
            }
          ]
        }'
```

### Example (Google Cloud, Anthropic managed)

```bash
curl https://claude.googleapis.com/v1/projects/$ANTHROPIC_GOOGLE_CLOUD_PROJECT/locations/global/workspaces/$ANTHROPIC_GOOGLE_CLOUD_WORKSPACE_ID/invoke/v1/messages \
    -H 'Content-Type: application/json' \
    -H 'anthropic-version: 2026-10-21' \
    -H "Authorization: Bearer $(gcloud auth application-default print-access-token)" \
    --max-time 600 \
    -d '{
          "max_tokens": 1024,
          "messages": [
            {
              "content": "Hello, world",
              "role": "user"
            }
          ],
          "model": "claude-opus-5-5",
          "stream": false,
          "system": [
            {
              "text": "Today'\''s date is 2024-06-01.",
              "type": "text"
            }
          ],
          "thinking": {
            "type": "adaptive"
          },
          "tools": [
            {
              "input_schema": {
                "type": "object",
                "properties": {
                  "location": {
                    "description": "The city and state, e.g. San Francisco, CA",
                    "type": "string"
                  },
                  "unit": {
                    "description": "Unit for the output - one of (celsius, fahrenheit)",
                    "type": "string"
                  }
                },
                "required": [
                  "location"
                ]
              },
              "name": "name"
            }
          ]
        }'
```

### Example (Microsoft Foundry)

```bash
curl https://$ANTHROPIC_FOUNDRY_RESOURCE.services.ai.azure.com/anthropic/v1/messages \
    -H 'Content-Type: application/json' \
    -H 'anthropic-version: 2026-10-21' \
    -H "api-key: $ANTHROPIC_FOUNDRY_API_KEY" \
    --max-time 600 \
    -d '{
          "max_tokens": 1024,
          "messages": [
            {
              "content": "Hello, world",
              "role": "user"
            }
          ],
          "model": "claude-opus-5-5",
          "stream": false,
          "system": [
            {
              "text": "Today'\''s date is 2024-06-01.",
              "type": "text"
            }
          ],
          "thinking": {
            "type": "adaptive"
          },
          "tools": [
            {
              "input_schema": {
                "type": "object",
                "properties": {
                  "location": {
                    "description": "The city and state, e.g. San Francisco, CA",
                    "type": "string"
                  },
                  "unit": {
                    "description": "Unit for the output - one of (celsius, fahrenheit)",
                    "type": "string"
                  }
                },
                "required": [
                  "location"
                ]
              },
              "name": "name"
            }
          ]
        }'
```

### Example (Google Cloud, Google managed)

```bash
curl https://aiplatform.googleapis.com/v1/projects/$ANTHROPIC_VERTEX_PROJECT_ID/locations/global/publishers/anthropic/models/claude-opus-5-5:rawPredict \
    -H 'Content-Type: application/json' \
    -H "Authorization: Bearer $(gcloud auth application-default print-access-token)" \
    --max-time 600 \
    -d '{
          "anthropic_version": "2026-10-21",
          "max_tokens": 1024,
          "messages": [
            {
              "content": "Hello, world",
              "role": "user"
            }
          ],
          "stream": false,
          "system": [
            {
              "text": "Today'\''s date is 2024-06-01.",
              "type": "text"
            }
          ],
          "thinking": {
            "type": "adaptive"
          },
          "tools": [
            {
              "input_schema": {
                "type": "object",
                "properties": {
                  "location": {
                    "description": "The city and state, e.g. San Francisco, CA",
                    "type": "string"
                  },
                  "unit": {
                    "description": "Unit for the output - one of (celsius, fahrenheit)",
                    "type": "string"
                  }
                },
                "required": [
                  "location"
                ]
              },
              "name": "name"
            }
          ]
        }'
```

## Count tokens in a Message

**POST** `/v1/messages/count_tokens`

Count the number of tokens in a Message.

The Token Count API can be used to count the number of tokens in a Message, including tools, images, and documents, without creating it.

Learn more about token counting in our [user guide](https://platform.claude.com/docs/en/build-with-claude/token-counting?sdk=http)

### Headers

- `"anthropic-version": optional string`

  The version of the Claude API you want to use.

  Read more about versioning and our version history [here](https://platform.claude.com/docs/en/api/versioning?sdk=http).

- `"anthropic-beta": optional array of AnthropicBeta`

  Optional header to specify the beta version(s) you want to use.

  - `string`

  - `"computer-use-2024-10-22"`

  - `"computer-use-2025-01-24"`

  - `"output-128k-2025-02-19"`

  - `"mcp-client-2025-04-04"`

  - `"mcp-client-2025-11-20"`

  - `"dev-full-thinking-2025-05-14"`

  - `"interleaved-thinking-2025-05-14"`

  - `"code-execution-2025-05-22"`

  - `"context-1m-2025-08-07"`

  - `"context-management-2025-06-27"`

  - `"model-context-window-exceeded-2025-08-26"`

  - `"fast-mode-2026-02-01"`

  - `"output-300k-2026-03-24"`

  - `"user-profiles-2026-03-24"`

  - `"user-profiles-2026-08-18"`

  - `"user-profiles-2026-09-04"`

  - `"advisor-tool-2026-03-01"`

  - `"managed-agents-2026-04-01"`

  - `"dreaming-2026-04-21"`

  - `"thinking-token-count-2026-05-13"`

  - `"server-side-fallback-2026-06-01"`

  - `"server-side-fallback-2026-07-01"`

  - `"fallback-credit-2026-06-01"`

  - `"fallback-credit-2026-07-01"`

  - `"agent-memory-2026-07-22"`

  - `"mid-conversation-tool-changes-2026-07-01"`

  - `"compact-2026-01-12"`

  - `"computer-use-2025-11-24"`

  - `"mcp-tunnels-2026-06-22"`

  - `"structured-outputs-2025-11-13"`

  - `"task-budgets-2026-03-13"`

  - `"thinking-display-updates-2026-08-18"`

  - `"mid-conversation-output-config-2026-07-01"`

  - `"thinking-binding-controls-2026-08-01"`

  - `"mid-conversation-system-clear-at-2026-08-21"`

  - `"compact-2026-09-04"`

  - `"inline-tools-2026-09-15"`

  - `"mcp-client-2026-09-15"`

  - `"ce-plugins-2026-09-01"`

  - `"spend-limit-reads-2026-09-26"`

  - `"telemetry-destinations-2026-08-11"`

  - `"webhooks-2026-10-07"`

  - `"admin-user-sign-out-2026-10-08"`

  - `"message-threads-2026-08-12"`

  - `"analytics-usage-cost-2026-08-24"`

  - `"experimental-claude-tag-2026-10-21"`

  - `"admin-ip-allowlist-2026-10-22"`

  - `"ce-claude-code-managed-settings-2026-10-06"`

  - `"ce-connectors-2026-09-16"`

  - `"ce-project-tags-2026-10-09"`

  - `"efs-2026-10-01"`

  - `"google-managed-data-controls-2026-09-01"`

  - `"mcp-client-2026-11-21"`

  - `"platform-efs-attestation-2026-11-05"`

  - `"resumption-2026-10-08"`

  - `"thinking-display-titles-2026-12-01"`

  - `"user-profiles-billing-2026-10-01"`

- `"anthropic-user-profile-id": optional string`

  The user profile ID to attribute this request to. Use when acting on behalf of a party other than your organization.

- `"anthropic-workspace-id": optional string`

  Optional header to select the Workspace for this request. The value is a Workspace ID (for example, `wrkspc_011CZkZaBF1tNoB5wlCeusgy`).

  Only needed for credentials that can act on more than one Workspace. A credential that belongs to a specific Workspace may omit it; if sent, it must match that Workspace.

### Body parameters

- `messages: array of BetaMessageParam`

  Input messages.

  Our models are trained to operate on alternating `user` and `assistant` conversational turns. When creating a new `Message`, you specify the prior conversational turns with the `messages` parameter, and the model then generates the next `Message` in the conversation. Consecutive `user` or `assistant` turns in your request will be combined into a single turn.

  Each input message must be an object with a `role` and `content`. You can specify a single `user`-role message, or you can include multiple `user` and `assistant` messages.

  If the final message uses the `assistant` role, the response content will continue immediately from the content in that message. This can be used to constrain part of the model's response. This is called prefill. On models that don't support prefill, creating a message that ends with a partial `assistant` response returns a 400 error. See [Prefill not supported](https://platform.claude.com/docs/en/api/errors?sdk=http#prefill-not-supported).

  Example with a single `user` message:

  ```json
  [{"role": "user", "content": "Hello, Claude"}]
  ```

  Example with multiple conversational turns:

  ```json
  [
    {"role": "user", "content": "Hello there."},
    {"role": "assistant", "content": "Hi, I'm Claude. How can I help you?"},
    {"role": "user", "content": "Can you explain LLMs in plain English?"},
  ]
  ```

  Example with a partially-filled response from Claude, for models that support prefill:

  ```json
  [
    {"role": "user", "content": "What's the Greek name for Sun? (A) Sol (B) Helios (C) Sun"},
    {"role": "assistant", "content": "The best answer is ("},
  ]
  ```

  Each input message `content` may be either a single `string` or an array of content blocks, where each block has a specific `type`. Using a `string` for `content` is shorthand for an array of one content block of type `"text"`. The following input messages are equivalent:

  ```json
  {"role": "user", "content": "Hello, Claude"}
  ```

  ```json
  {"role": "user", "content": [{"type": "text", "text": "Hello, Claude"}]}
  ```

  See [input examples](https://platform.claude.com/docs/en/build-with-claude/working-with-messages?sdk=http).

  Note that if you want to include a [system prompt](https://platform.claude.com/docs/en/build-with-claude/prompt-engineering/claude-prompting-best-practices?sdk=http#give-claude-a-role), you can use the top-level `system` parameter.

  There is a limit of 100,000 messages in a single request.

  - `BetaUserMessageParam object`

    - `content: BetaMessageContentParam`

      - `string`

      - `array of BetaContentBlockParam`

        - `BetaTextBlockParam object`

          - `type: "text"`

          - `text: string`

            minLength: 1

          - `cache_control: optional BetaCacheControlEphemeral or null`

            Create a cache control breakpoint at this content block.

            - `type: "ephemeral"`

            - `ttl: optional "5m" or "1h"`

              The time-to-live for the cache control breakpoint.

              This may be one the following values:

              - `5m`: 5 minutes
              - `1h`: 1 hour

              Defaults to `5m`. See [prompt caching pricing](https://platform.claude.com/docs/en/build-with-claude/prompt-caching?sdk=http) for details.

              - `"5m"`

              - `"1h"`

          - `citations: optional array of BetaTextCitationParam or null`

            - `BetaCitationCharLocationParam object`

              - `type: "char_location"`

              - `cited_text: string`

              - `document_index: number`

                minimum: 0

              - `document_title: string or null`

                minLength: 1, maxLength: 500

              - `end_char_index: number`

              - `start_char_index: number`

                minimum: 0

            - `BetaCitationPageLocationParam object`

              - `type: "page_location"`

              - `cited_text: string`

              - `document_index: number`

                minimum: 0

              - `document_title: string or null`

                minLength: 1, maxLength: 500

              - `end_page_number: number`

              - `start_page_number: number`

                minimum: 1

            - `BetaCitationContentBlockLocationParam object`

              - `type: "content_block_location"`

              - `cited_text: string`

                The full text of the cited block range, concatenated.

                Always equals the contents of `content[start_block_index:end_block_index]` joined together. The text block is the minimal citable unit; this field is never a substring of a single block. Not counted toward output tokens, and not counted toward input tokens when sent back in subsequent turns.

              - `document_index: number`

                minimum: 0

              - `document_title: string or null`

                minLength: 1, maxLength: 500

              - `end_block_index: number`

                Exclusive 0-based end index of the cited block range in the source's `content` array.

                Always greater than `start_block_index`; a single-block citation has `end_block_index = start_block_index + 1`.

              - `start_block_index: number`

                0-based index of the first cited block in the source's `content` array.

                minimum: 0

            - `BetaCitationWebSearchResultLocationParam object`

              - `type: "web_search_result_location"`

              - `cited_text: string`

              - `encrypted_index: string`

              - `title: string or null`

                minLength: 1, maxLength: 512

              - `url: string`

                minLength: 1

            - `BetaCitationSearchResultLocationParam object`

              - `type: "search_result_location"`

              - `cited_text: string`

                The full text of the cited block range, concatenated.

                Always equals the contents of `content[start_block_index:end_block_index]` joined together. The text block is the minimal citable unit; this field is never a substring of a single block. Not counted toward output tokens, and not counted toward input tokens when sent back in subsequent turns.

              - `end_block_index: number`

                Exclusive 0-based end index of the cited block range in the source's `content` array.

                Always greater than `start_block_index`; a single-block citation has `end_block_index = start_block_index + 1`.

              - `search_result_index: number`

                0-based index of the cited search result among all `search_result` content blocks in the request, in the order they appear across messages and tool results.

                Counted separately from `document_index`; server-side web search results are not included in this count.

                minimum: 0

              - `source: string`

              - `start_block_index: number`

                0-based index of the first cited block in the source's `content` array.

                minimum: 0

              - `title: string or null`

        - `BetaImageBlockParam object`

          - `type: "image"`

          - `source: BetaBase64ImageSource or BetaURLImageSource or BetaFileImageSource`

            - `BetaBase64ImageSource object`

              - `type: "base64"`

              - `data: string`

                format: byte

              - `media_type: "image/jpeg" or "image/png" or "image/gif" or "image/webp"`

                - `"image/jpeg"`

                - `"image/png"`

                - `"image/gif"`

                - `"image/webp"`

            - `BetaURLImageSource object`

              - `type: "url"`

              - `url: string`

            - `BetaFileImageSource object`

              - `type: "file"`

              - `file_id: string`

          - `cache_control: optional BetaCacheControlEphemeral or null`

            Create a cache control breakpoint at this content block.

          - `transformations: optional BetaImageTransformationsParam or null`

            Configures the transformations the server applies to this image before the model observes it. Each key names a condition the server transforms images for; its value selects the transformation applied. Omitted keys keep their default behavior, and an empty object is equivalent to omitting the field.

            - `oversized_image: optional "downsize" or "error"`

              What the server does when this image exceeds the model's maximum image size. `"downsize"` (the default) scales the image down to fit, which changes the dimensions the model observes without telling you. `"error"` instead rejects the request with a 400 error naming the image's dimensions and the largest dimensions that fit, so you can scale the image deliberately — your image is never silently scaled down.

              - `"downsize"`

              - `"error"`

        - `BetaRequestDocumentBlock object`

          - `type: "document"`

          - `source: BetaBase64PDFSource or BetaPlainTextSource or BetaContentBlockSource or 2 more`

            - `BetaBase64PDFSource object`

              - `type: "base64"`

              - `data: string`

                format: byte

              - `media_type: "application/pdf"`

            - `BetaPlainTextSource object`

              - `type: "text"`

              - `data: string`

              - `media_type: "text/plain"`

            - `BetaContentBlockSource object`

              - `type: "content"`

              - `content: string or array of BetaContentBlockSourceContent`

                - `string`

                - `BetaContentBlockSourceContent = array of BetaContentBlockSourceContent`

                  - `BetaTextBlockParam object`

                  - `BetaImageBlockParam object`

            - `BetaURLPDFSource object`

              - `type: "url"`

              - `url: string`

            - `BetaFileDocumentSource object`

              - `type: "file"`

              - `file_id: string`

          - `cache_control: optional BetaCacheControlEphemeral or null`

            Create a cache control breakpoint at this content block.

          - `citations: optional BetaCitationsConfigParam or null`

            - `enabled: optional boolean`

          - `context: optional string or null`

            minLength: 1

          - `title: optional string or null`

            minLength: 1, maxLength: 500

        - `BetaSearchResultBlockParam object`

          - `type: "search_result"`

          - `content: array of BetaTextBlockParam`

            - `type: "text"`

            - `text: string`

              minLength: 1

            - `cache_control: optional BetaCacheControlEphemeral or null`

              Create a cache control breakpoint at this content block.

            - `citations: optional array of BetaTextCitationParam or null`

          - `source: string`

          - `title: string`

          - `cache_control: optional BetaCacheControlEphemeral or null`

            Create a cache control breakpoint at this content block.

          - `citations: optional BetaCitationsConfigParam`

        - `BetaThinkingBlockParam object`

          - `type: "thinking"`

          - `signature: string`

            The `signature` value of this thinking block, exactly as returned by the API in a previous response. Used to verify that the block was generated by Claude.

            Thinking blocks must be passed back unmodified and in their original order; a modified block results in a 400 `invalid_request_error`.

          - `thinking: string`

            The `thinking` text of this block as returned by the API.

        - `BetaRedactedThinkingBlockParam object`

          - `type: "redacted_thinking"`

          - `data: string`

            The `data` value of this redacted thinking block, exactly as returned by the API in a previous response. Opaque and encrypted; pass it back unchanged.

        - `BetaToolUseBlockParam object`

          - `type: "tool_use"`

          - `id: string`

            pattern: ^[a-zA-Z0-9_-]+$

          - `input: map[unknown]`

          - `name: string`

            minLength: 1, maxLength: 200

          - `cache_control: optional BetaCacheControlEphemeral or null`

            Create a cache control breakpoint at this content block.

          - `caller: optional BetaDirectCaller or BetaServerToolCaller or BetaServerToolCaller20260120`

            - `BetaDirectCaller object`

              Tool invocation directly from the model.

              - `type: "direct"`

            - `BetaServerToolCaller object`

              Tool invocation generated by a server-side tool.

              - `type: "code_execution_20250825"`

              - `tool_id: string`

                pattern: ^srvtoolu_[a-zA-Z0-9_]+$

            - `BetaServerToolCaller20260120 object`

              - `type: "code_execution_20260120"`

              - `tool_id: string`

                pattern: ^srvtoolu_[a-zA-Z0-9_]+$

          - `toolset_name: optional string or null`

            For a toolset member tool_use, the toolset family this member belongs to.

            minLength: 1, maxLength: 64, pattern: ^[a-zA-Z0-9_-]+$

        - `BetaToolResultBlockParam object`

          - `type: "tool_result"`

          - `tool_use_id: string`

            pattern: ^[a-zA-Z0-9_-]+$

          - `cache_control: optional BetaCacheControlEphemeral or null`

            Create a cache control breakpoint at this content block.

          - `content: optional string or array of BetaTextBlockParam or BetaImageBlockParam or BetaSearchResultBlockParam or 3 more`

            - `string`

            - `array of BetaTextBlockParam or BetaImageBlockParam or BetaSearchResultBlockParam or 3 more`

              - `BetaTextBlockParam object`

              - `BetaImageBlockParam object`

              - `BetaSearchResultBlockParam object`

              - `BetaRequestDocumentBlock object`

              - `BetaToolReferenceBlockParam object`

                Tool reference block that can be included in tool_result content.

                - `type: "tool_reference"`

                - `tool_name: string`

                  minLength: 1, maxLength: 256, pattern: ^[a-zA-Z0-9_-]{1,256}$

                - `cache_control: optional BetaCacheControlEphemeral or null`

                  Create a cache control breakpoint at this content block.

              - `BetaBrowserStateBlockParam object`

                The caller's browser state after a browser toolset member call —
                the full inventory of open tabs, which tab is active, and any side
                effects (tabs opened, download state changes) the call produced.

                At most one per `tool_result`, only on a non-error result answering a
                browser toolset member `tool_use`. The server renders the
                model-visible text from it; the model never sees the raw fields.

                - `type: "browser_state"`

                - `tabs: array of BetaBrowserStateTabEntry`

                  All tabs open in the browser after this call — the full inventory, not a delta. May be empty. Whenever non-empty, exactly one entry carries `active: true`.

                  maxItems: 100

                  - `tab_id: string`

                    The caller-assigned identifier for this tab, unique within the inventory.

                    minLength: 1, maxLength: 4096, pattern: ^[^\x00-\x1f\x7f-\x9f\u2028\u2029]*$

                  - `title: string`

                    The title of the page the tab is showing. May be empty.

                    maxLength: 4096, pattern: ^[^\x00-\x1f\x7f-\x9f\u2028\u2029]*$

                  - `url: string`

                    The URL of the page the tab is showing. May be empty.

                    maxLength: 4096, pattern: ^[^\x00-\x1f\x7f-\x9f\u2028\u2029]*$

                  - `active: optional boolean`

                    Whether this tab is the active tab after this call. Whenever `tabs` is non-empty, exactly one entry is marked `active: true`.

                - `cache_control: optional BetaCacheControlEphemeral or null`

                  Create a cache control breakpoint at this content block.

                - `state_changes: optional array of BetaBrowserStateChange or null`

                  Tabs opened and download state changes during this call. "Nothing to report" is expressed by omitting the field, never by an empty list.

                  minItems: 1, maxItems: 200

                  - `BetaBrowserStateChangeTabOpened object`

                    A tab this call's execution opened that remains open at its end —
                    the creation delta of the `tabs` inventory, not an event log.

                    Carries only the `tab_id`; the tab's `title` and `url` live on its
                    `tabs` entry, which must include the same `tab_id`. A tab opened
                    during a failed call gets no deferred `tab_opened`; it simply appears
                    in the next result's `tabs` inventory.

                    - `type: "tab_opened"`

                    - `tab_id: string`

                      The `tab_id` of the opened tab, present in `tabs`.

                      minLength: 1, maxLength: 4096, pattern: ^[^\x00-\x1f\x7f-\x9f\u2028\u2029]*$

                  - `BetaBrowserStateChangeDownloadStarted object`

                    A file download that started during this call.

                    - `type: "download_started"`

                    - `download_id: string`

                      The caller-assigned identifier for this download, stable across the state changes reporting it.

                      minLength: 1, maxLength: 4096, pattern: ^[^\x00-\x1f\x7f-\x9f\u2028\u2029]*$

                    - `url: string`

                      The final post-redirect URL the download was served from.

                      maxLength: 4096, pattern: ^[^\x00-\x1f\x7f-\x9f\u2028\u2029]*$

                  - `BetaBrowserStateChangeDownloadCompleted object`

                    A file download that finished during this call, reported with the
                    same `download_id` as its `download_started` — or without a prior
                    `download_started`, when the download finished during the call that
                    started it (at most one state change per `download_id` per result).

                    - `type: "download_completed"`

                    - `download_id: string`

                      The caller-assigned identifier for this download, stable across the state changes reporting it.

                      minLength: 1, maxLength: 4096, pattern: ^[^\x00-\x1f\x7f-\x9f\u2028\u2029]*$

                    - `url: string`

                      The final post-redirect URL the download was served from.

                      maxLength: 4096, pattern: ^[^\x00-\x1f\x7f-\x9f\u2028\u2029]*$

                    - `path: optional string or null`

                      Where the executor saved the file, on the executor's filesystem. Only included when another tool in the same environment can read the file at that path.

                      maxLength: 4096, pattern: ^[^\x00-\x1f\x7f-\x9f\u2028\u2029]*$

                    - `size_bytes: optional number or null`

                      The completed download's size.

                      minimum: 0

                  - `BetaBrowserStateChangeDownloadFailed object`

                    A file download that failed — or was cancelled — during this call.

                    - `type: "download_failed"`

                    - `download_id: string`

                      The caller-assigned identifier for this download, stable across the state changes reporting it.

                      minLength: 1, maxLength: 4096, pattern: ^[^\x00-\x1f\x7f-\x9f\u2028\u2029]*$

                    - `url: string`

                      The final post-redirect URL the download was served from.

                      maxLength: 4096, pattern: ^[^\x00-\x1f\x7f-\x9f\u2028\u2029]*$

                    - `error: optional string or null`

                      The failure or cancellation detail, when known.

                      maxLength: 4096, pattern: ^[^\x00-\x1f\x7f-\x9f\u2028\u2029]*$

          - `is_error: optional boolean`

          - `status: optional "running" or "completed" or "failed"`

            The state of the tool call after this result. `running` keeps the call open, so that later `user` messages can send more results for it. `running` works only for a call to a custom tool that the request defines, and only when the model made that call directly, not from code execution. The request must then declare the `wait_20261101` tool. `completed` and `failed` end the call, and `failed` means the same as `is_error: true`. `status` and `is_error` cannot be sent together. Without `status`, the call ends as `failed` if `is_error` is true, and as `completed` otherwise.

            - `"running"`

            - `"completed"`

            - `"failed"`

          - `toolset_name: optional string or null`

            For a toolset member tool_result, the toolset family of the paired tool_use.

            minLength: 1, maxLength: 64, pattern: ^[a-zA-Z0-9_-]+$

        - `BetaServerToolUseBlockParam object`

          - `type: "server_tool_use"`

          - `id: string`

            pattern: ^srvtoolu_[a-zA-Z0-9_]+$

          - `input: map[unknown]`

          - `name: "advisor" or "web_search" or "web_fetch" or 5 more`

            - `"advisor"`

            - `"web_search"`

            - `"web_fetch"`

            - `"code_execution"`

            - `"bash_code_execution"`

            - `"text_editor_code_execution"`

            - `"tool_search_tool_regex"`

            - `"tool_search_tool_bm25"`

          - `cache_control: optional BetaCacheControlEphemeral or null`

            Create a cache control breakpoint at this content block.

          - `caller: optional BetaDirectCaller or BetaServerToolCaller or BetaServerToolCaller20260120`

            - `BetaDirectCaller object`

              Tool invocation directly from the model.

            - `BetaServerToolCaller object`

              Tool invocation generated by a server-side tool.

            - `BetaServerToolCaller20260120 object`

        - `BetaWebSearchToolResultBlockParam object`

          - `type: "web_search_tool_result"`

          - `content: BetaWebSearchToolResultBlockParamContent`

            - `ResultBlock = array of BetaWebSearchResultBlockParam`

              - `type: "web_search_result"`

              - `encrypted_content: string`

              - `title: string`

              - `url: string`

              - `page_age: optional string or null`

            - `BetaWebSearchToolRequestErrorObject object`

              - `type: "web_search_tool_result_error"`

              - `error_code: BetaWebSearchToolResultErrorCode`

                - `"invalid_tool_input"`

                - `"unavailable"`

                - `"max_uses_exceeded"`

                - `"too_many_requests"`

                - `"query_too_long"`

                - `"request_too_large"`

          - `tool_use_id: string`

            pattern: ^srvtoolu_[a-zA-Z0-9_]+$

          - `cache_control: optional BetaCacheControlEphemeral or null`

            Create a cache control breakpoint at this content block.

          - `caller: optional BetaDirectCaller or BetaServerToolCaller or BetaServerToolCaller20260120`

            - `BetaDirectCaller object`

              Tool invocation directly from the model.

            - `BetaServerToolCaller object`

              Tool invocation generated by a server-side tool.

            - `BetaServerToolCaller20260120 object`

        - `BetaWebFetchToolResultBlockParam object`

          - `type: "web_fetch_tool_result"`

          - `content: BetaWebFetchToolResultErrorBlockParam or BetaWebFetchBlockParam`

            - `BetaWebFetchToolResultErrorBlockParam object`

              - `type: "web_fetch_tool_result_error"`

              - `error_code: BetaWebFetchToolResultErrorCode`

                - `"invalid_tool_input"`

                - `"url_too_long"`

                - `"url_not_allowed"`

                - `"url_not_in_prior_context"`

                - `"url_not_accessible"`

                - `"unsupported_content_type"`

                - `"too_many_requests"`

                - `"max_uses_exceeded"`

                - `"unavailable"`

                - `"content_too_large"`

            - `BetaWebFetchBlockParam object`

              - `type: "web_fetch_result"`

              - `content: BetaRequestDocumentBlock`

              - `url: string`

                Fetched content URL

              - `retrieved_at: optional string or null`

                ISO 8601 timestamp when the content was retrieved

          - `tool_use_id: string`

            pattern: ^srvtoolu_[a-zA-Z0-9_]+$

          - `cache_control: optional BetaCacheControlEphemeral or null`

            Create a cache control breakpoint at this content block.

          - `caller: optional BetaDirectCaller or BetaServerToolCaller or BetaServerToolCaller20260120`

            - `BetaDirectCaller object`

              Tool invocation directly from the model.

            - `BetaServerToolCaller object`

              Tool invocation generated by a server-side tool.

            - `BetaServerToolCaller20260120 object`

        - `BetaAdvisorToolResultBlockParam object`

          - `type: "advisor_tool_result"`

          - `content: BetaAdvisorToolResultErrorParam or BetaAdvisorResultBlockParam or BetaAdvisorRedactedResultBlockParam`

            - `BetaAdvisorToolResultErrorParam object`

              - `type: "advisor_tool_result_error"`

              - `error_code: "max_uses_exceeded" or "prompt_too_long" or "too_many_requests" or 4 more`

                - `"max_uses_exceeded"`

                - `"prompt_too_long"`

                - `"too_many_requests"`

                - `"overloaded"`

                - `"unavailable"`

                - `"execution_time_exceeded"`

                - `"model_not_found"`

            - `BetaAdvisorResultBlockParam object`

              - `type: "advisor_result"`

              - `text: string`

              - `stop_reason: optional string or null`

            - `BetaAdvisorRedactedResultBlockParam object`

              - `type: "advisor_redacted_result"`

              - `encrypted_content: string`

                Opaque blob produced by a prior response; must be round-tripped verbatim.

              - `stop_reason: optional string or null`

          - `tool_use_id: string`

            pattern: ^srvtoolu_[a-zA-Z0-9_]+$

          - `cache_control: optional BetaCacheControlEphemeral or null`

            Create a cache control breakpoint at this content block.

        - `BetaCodeExecutionToolResultBlockParam object`

          - `type: "code_execution_tool_result"`

          - `content: BetaCodeExecutionToolResultBlockParamContent`

            - `BetaCodeExecutionToolResultErrorParam object`

              - `type: "code_execution_tool_result_error"`

              - `error_code: BetaCodeExecutionToolResultErrorCode`

                - `"invalid_tool_input"`

                - `"unavailable"`

                - `"too_many_requests"`

                - `"execution_time_exceeded"`

            - `BetaCodeExecutionResultBlockParam object`

              - `type: "code_execution_result"`

              - `content: array of BetaCodeExecutionOutputBlockParam`

                - `type: "code_execution_output"`

                - `file_id: string`

              - `return_code: number`

              - `stderr: string`

              - `stdout: string`

            - `BetaEncryptedCodeExecutionResultBlockParam object`

              The output and exit code of Python code that Claude ran with the code execution tool, with standard output in encrypted form, sent back in a later request.

              - `type: "encrypted_code_execution_result"`

              - `content: array of BetaCodeExecutionOutputBlockParam`

                - `type: "code_execution_output"`

                - `file_id: string`

              - `encrypted_stdout: string`

              - `return_code: number`

              - `stderr: string`

          - `tool_use_id: string`

            pattern: ^srvtoolu_[a-zA-Z0-9_]+$

          - `cache_control: optional BetaCacheControlEphemeral or null`

            Create a cache control breakpoint at this content block.

        - `BetaBashCodeExecutionToolResultBlockParam object`

          - `type: "bash_code_execution_tool_result"`

          - `content: BetaBashCodeExecutionToolResultErrorParam or BetaBashCodeExecutionResultBlockParam`

            - `BetaBashCodeExecutionToolResultErrorParam object`

              - `type: "bash_code_execution_tool_result_error"`

              - `error_code: "invalid_tool_input" or "unavailable" or "too_many_requests" or 2 more`

                - `"invalid_tool_input"`

                - `"unavailable"`

                - `"too_many_requests"`

                - `"execution_time_exceeded"`

                - `"output_file_too_large"`

            - `BetaBashCodeExecutionResultBlockParam object`

              - `type: "bash_code_execution_result"`

              - `content: array of BetaBashCodeExecutionOutputBlockParam`

                - `type: "bash_code_execution_output"`

                - `file_id: string`

              - `return_code: number`

              - `stderr: string`

              - `stdout: string`

          - `tool_use_id: string`

            pattern: ^srvtoolu_[a-zA-Z0-9_]+$

          - `cache_control: optional BetaCacheControlEphemeral or null`

            Create a cache control breakpoint at this content block.

        - `BetaTextEditorCodeExecutionToolResultBlockParam object`

          - `type: "text_editor_code_execution_tool_result"`

          - `content: BetaTextEditorCodeExecutionToolResultErrorParam or BetaTextEditorCodeExecutionViewResultBlockParam or BetaTextEditorCodeExecutionCreateResultBlockParam or BetaTextEditorCodeExecutionStrReplaceResultBlockParam`

            - `BetaTextEditorCodeExecutionToolResultErrorParam object`

              - `type: "text_editor_code_execution_tool_result_error"`

              - `error_code: "invalid_tool_input" or "unavailable" or "too_many_requests" or 2 more`

                - `"invalid_tool_input"`

                - `"unavailable"`

                - `"too_many_requests"`

                - `"execution_time_exceeded"`

                - `"file_not_found"`

              - `error_message: optional string or null`

            - `BetaTextEditorCodeExecutionViewResultBlockParam object`

              - `type: "text_editor_code_execution_view_result"`

              - `content: string`

              - `file_type: "text" or "image" or "pdf"`

                - `"text"`

                - `"image"`

                - `"pdf"`

              - `num_lines: optional number or null`

              - `start_line: optional number or null`

              - `total_lines: optional number or null`

            - `BetaTextEditorCodeExecutionCreateResultBlockParam object`

              - `type: "text_editor_code_execution_create_result"`

              - `is_file_update: boolean`

            - `BetaTextEditorCodeExecutionStrReplaceResultBlockParam object`

              - `type: "text_editor_code_execution_str_replace_result"`

              - `lines: optional array of string or null`

              - `new_lines: optional number or null`

              - `new_start: optional number or null`

              - `old_lines: optional number or null`

              - `old_start: optional number or null`

          - `tool_use_id: string`

            pattern: ^srvtoolu_[a-zA-Z0-9_]+$

          - `cache_control: optional BetaCacheControlEphemeral or null`

            Create a cache control breakpoint at this content block.

        - `BetaToolSearchToolResultBlockParam object`

          - `type: "tool_search_tool_result"`

          - `content: BetaToolSearchToolResultErrorParam or BetaToolSearchToolSearchResultBlockParam`

            - `BetaToolSearchToolResultErrorParam object`

              - `type: "tool_search_tool_result_error"`

              - `error_code: "invalid_tool_input" or "unavailable" or "too_many_requests" or "execution_time_exceeded"`

                - `"invalid_tool_input"`

                - `"unavailable"`

                - `"too_many_requests"`

                - `"execution_time_exceeded"`

              - `error_message: optional string or null`

            - `BetaToolSearchToolSearchResultBlockParam object`

              - `type: "tool_search_tool_search_result"`

              - `tool_references: array of BetaToolReferenceBlockParam`

                - `type: "tool_reference"`

                - `tool_name: string`

                  minLength: 1, maxLength: 256, pattern: ^[a-zA-Z0-9_-]{1,256}$

                - `cache_control: optional BetaCacheControlEphemeral or null`

                  Create a cache control breakpoint at this content block.

          - `tool_use_id: string`

            pattern: ^srvtoolu_[a-zA-Z0-9_]+$

          - `cache_control: optional BetaCacheControlEphemeral or null`

            Create a cache control breakpoint at this content block.

        - `BetaMCPToolUseBlockParam object`

          - `type: "mcp_tool_use"`

          - `id: string`

            pattern: ^[a-zA-Z0-9_-]+$

          - `input: map[unknown]`

          - `name: string`

          - `server_name: string`

            The name of the MCP server

          - `cache_control: optional BetaCacheControlEphemeral or null`

            Create a cache control breakpoint at this content block.

        - `BetaRequestMCPToolResultBlockParam object`

          - `type: "mcp_tool_result"`

          - `tool_use_id: string`

            pattern: ^[a-zA-Z0-9_-]+$

          - `cache_control: optional BetaCacheControlEphemeral or null`

            Create a cache control breakpoint at this content block.

          - `content: optional string or array of BetaMCPToolResultContentParam`

            - `string`

            - `BetaMCPToolResultBlockParamContent = array of BetaMCPToolResultContentParam`

              - `BetaTextBlockParam object`

              - `BetaMCPToolResultImageBlockParam object`

                An image from an MCP tool's result, sent back from an earlier response.

                - `type: "image"`

                - `source: BetaBase64ImageSource`

                  The image's media type and base64 data.

                  - `BetaBase64ImageSource object`

                - `transformations: optional BetaImageTransformationsParam or null`

                  Configures the transformations the server applies to this image before the model observes it.

          - `is_error: optional boolean`

        - `BetaContainerUploadBlockParam object`

          A content block that represents a file to be uploaded to the container
          Files uploaded via this block will be available in the container's input directory.

          - `type: "container_upload"`

          - `file_id: string`

          - `cache_control: optional BetaCacheControlEphemeral or null`

            Create a cache control breakpoint at this content block.

        - `BetaCompactionBlockParam object`

          A compaction block containing summary of previous context.

          Users should round-trip these blocks from responses to subsequent requests
          to maintain context across compaction boundaries.

          When content is None, the block represents a failed compaction. The server
          treats these as no-ops. Empty string content is not allowed.

          - `type: "compaction"`

          - `cache_control: optional BetaCacheControlEphemeral or null`

            Create a cache control breakpoint at this content block.

          - `content: optional string or null`

            Summary of previously compacted content, or null if compaction failed

          - `encrypted_content: optional string or null`

            Opaque metadata from prior compaction, to be round-tripped verbatim

          - `signature: optional string or null`

            The block's signature as returned, to be sent back verbatim

          - `tool_changes: optional array of BetaRequestToolAdditionBlock or BetaRequestToolRemovalBlock or null`

            The tool changes of the compacted range, as the server returned them on this block: the `tool_addition` and `tool_removal` entries that take the request's `tools` to the tool set in effect at the end of the range. Send them back unchanged with the block.

            - `BetaRequestToolAdditionBlock object`

              Mid-conversation directive to make a tool available.

              `tool` is a reference to a tool (or MCP toolset) declared in the
              request's `tools`. Under the `inline-tools-2026-09-15` beta it may
              instead be a reference to a tool defined earlier in `messages`, or a
              `tool_definition` object that carries an inline tool definition in
              `definition` (the same object a `tools` entry holds). An `mcp_toolset`
              definition also requires `mcp-client-2026-09-15` or a later MCP beta. The tool is
              offered to the model from this point in the conversation onward.

              - `type: "tool_addition"`

              - `tool: BetaToolChangeToolReference or BetaToolChangeMCPToolReference or BetaToolChangeMCPToolsetReference or BetaToolChangeToolDefinitionParam`

                - `BetaToolChangeToolReference object`

                  Reference to a single tool, by the name the model uses to call it: a
                  tool declared in `tools` or defined by an earlier `tool_addition`
                  block. Does not accept the composed `{server}_{name}` form the server
                  assigns to MCP-resolved tools; use `mcp_tool_reference` or
                  `mcp_toolset_reference` for those.

                  - `type: "tool_reference"`

                  - `name: string`

                    pattern: ^[a-zA-Z0-9_-]{1,128}$

                - `BetaToolChangeMCPToolReference object`

                  Reference to a single MCP tool by its server and remote name; the
                  same `server_name`/`name` pair `mcp_tool_use` carries.

                  - `type: "mcp_tool_reference"`

                  - `name: string`

                  - `server_name: string`

                - `BetaToolChangeMCPToolsetReference object`

                  Reference to every tool in the named MCP server's toolset.

                  - `type: "mcp_toolset_reference"`

                  - `server_name: string`

                - `BetaToolChangeToolDefinitionParam object`

                  A tool defined by value: `definition` is a `tools` entry (any kind
                  `tools` accepts, an MCP toolset included). An `mcp_toolset` given here
                  also requires `mcp-client-2026-09-15` or a later MCP beta.

                  - `type: "tool_definition"`

                  - `definition: BetaToolUnion`

                    - `BetaTool object`

                      - `type: optional "custom" or null`

                      - `input_schema: object`

                        [JSON schema](https://json-schema.org/draft/2020-12) for this tool's input.

                        This defines the shape of the `input` that your tool accepts and that the model will produce.

                        - `type: "object"`

                        - `properties: optional map[unknown] or null`

                        - `required: optional array of string or null`

                      - `name: string`

                        Name of the tool.

                        This is how the tool will be called by the model and in `tool_use` blocks.

                        minLength: 1, maxLength: 128, pattern: ^[a-zA-Z0-9_-]{1,128}$

                      - `allowed_callers: optional array of "direct" or "code_execution_20250825" or "code_execution_20260120" or "code_execution_20260521"`

                        - `"direct"`

                        - `"code_execution_20250825"`

                        - `"code_execution_20260120"`

                        - `"code_execution_20260521"`

                      - `cache_control: optional BetaCacheControlEphemeral or null`

                        Create a cache control breakpoint at this content block.

                      - `defer_loading: optional boolean`

                        If true, tool will not be included in initial system prompt. Only loaded when returned via tool_reference from tool search.

                      - `description: optional string`

                        Description of what this tool does.

                        Tool descriptions should be as detailed as possible. The more information that the model has about what the tool is and how to use it, the better it will perform. You can use natural language descriptions to reinforce important aspects of the tool input JSON schema.

                      - `eager_input_streaming: optional boolean or null`

                        Enable eager input streaming for this tool. When true, tool input parameters will be streamed incrementally as they are generated, and types will be inferred on-the-fly rather than buffering the full JSON output. When false, streaming is disabled for this tool even if the fine-grained-tool-streaming beta is active. When null (default), uses the default behavior based on beta headers.

                      - `input_examples: optional array of map[unknown]`

                      - `strict: optional boolean`

                        When true, guarantees schema validation on tool names and inputs

                    - `BetaToolBash20241022 object`

                      - `type: "bash_20241022"`

                      - `name: "bash"`

                        Name of the tool.

                        This is how the tool will be called by the model and in `tool_use` blocks.

                      - `allowed_callers: optional array of "direct" or "code_execution_20250825" or "code_execution_20260120" or "code_execution_20260521"`

                        - `"direct"`

                        - `"code_execution_20250825"`

                        - `"code_execution_20260120"`

                        - `"code_execution_20260521"`

                      - `cache_control: optional BetaCacheControlEphemeral or null`

                        Create a cache control breakpoint at this content block.

                      - `defer_loading: optional boolean`

                        If true, tool will not be included in initial system prompt. Only loaded when returned via tool_reference from tool search.

                      - `input_examples: optional array of map[unknown]`

                      - `strict: optional boolean`

                        When true, guarantees schema validation on tool names and inputs

                    - `BetaToolBash20250124 object`

                      - `type: "bash_20250124"`

                      - `name: "bash"`

                        Name of the tool.

                        This is how the tool will be called by the model and in `tool_use` blocks.

                      - `allowed_callers: optional array of "direct" or "code_execution_20250825" or "code_execution_20260120" or "code_execution_20260521"`

                        - `"direct"`

                        - `"code_execution_20250825"`

                        - `"code_execution_20260120"`

                        - `"code_execution_20260521"`

                      - `cache_control: optional BetaCacheControlEphemeral or null`

                        Create a cache control breakpoint at this content block.

                      - `defer_loading: optional boolean`

                        If true, tool will not be included in initial system prompt. Only loaded when returned via tool_reference from tool search.

                      - `input_examples: optional array of map[unknown]`

                      - `strict: optional boolean`

                        When true, guarantees schema validation on tool names and inputs

                    - `BetaCodeExecutionTool20250522 object`

                      - `type: "code_execution_20250522"`

                      - `name: "code_execution"`

                        Name of the tool.

                        This is how the tool will be called by the model and in `tool_use` blocks.

                      - `allowed_callers: optional array of "direct" or "code_execution_20250825" or "code_execution_20260120" or "code_execution_20260521"`

                        - `"direct"`

                        - `"code_execution_20250825"`

                        - `"code_execution_20260120"`

                        - `"code_execution_20260521"`

                      - `cache_control: optional BetaCacheControlEphemeral or null`

                        Create a cache control breakpoint at this content block.

                      - `defer_loading: optional boolean`

                        If true, tool will not be included in initial system prompt. Only loaded when returned via tool_reference from tool search.

                      - `strict: optional boolean`

                        When true, guarantees schema validation on tool names and inputs

                    - `BetaCodeExecutionTool20250825 object`

                      - `type: "code_execution_20250825"`

                      - `name: "code_execution"`

                        Name of the tool.

                        This is how the tool will be called by the model and in `tool_use` blocks.

                      - `allowed_callers: optional array of "direct" or "code_execution_20250825" or "code_execution_20260120" or "code_execution_20260521"`

                        - `"direct"`

                        - `"code_execution_20250825"`

                        - `"code_execution_20260120"`

                        - `"code_execution_20260521"`

                      - `cache_control: optional BetaCacheControlEphemeral or null`

                        Create a cache control breakpoint at this content block.

                      - `defer_loading: optional boolean`

                        If true, tool will not be included in initial system prompt. Only loaded when returned via tool_reference from tool search.

                      - `strict: optional boolean`

                        When true, guarantees schema validation on tool names and inputs

                    - `BetaCodeExecutionTool20260120 object`

                      A `tools` entry for the code execution tool, version `code_execution_20260120`. It adds REPL state persistence to version `code_execution_20250825`.

                      REPL state persistence applies with programmatic tool calling. With it, the Python interpreter state, such as variable bindings, persists across requests that reuse the container.

                      See the [code execution tool guide](https://platform.claude.com/docs/en/agents-and-tools/tool-use/code-execution-tool?sdk=http#tool-versions) to learn what each tool version adds.

                      - `type: "code_execution_20260120"`

                      - `name: "code_execution"`

                        Name of the tool.

                        This is how the tool will be called by the model and in `tool_use` blocks.

                      - `allowed_callers: optional array of "direct" or "code_execution_20250825" or "code_execution_20260120" or "code_execution_20260521"`

                        - `"direct"`

                        - `"code_execution_20250825"`

                        - `"code_execution_20260120"`

                        - `"code_execution_20260521"`

                      - `cache_control: optional BetaCacheControlEphemeral or null`

                        Create a cache control breakpoint at this content block.

                      - `defer_loading: optional boolean`

                        If true, tool will not be included in initial system prompt. Only loaded when returned via tool_reference from tool search.

                      - `strict: optional boolean`

                        When true, guarantees schema validation on tool names and inputs

                    - `BetaCodeExecutionTool20260521 object`

                      Code execution tool with REPL state persistence.

                      - `type: "code_execution_20260521"`

                      - `name: "code_execution"`

                        Name of the tool.

                        This is how the tool will be called by the model and in `tool_use` blocks.

                      - `allowed_callers: optional array of "direct" or "code_execution_20250825" or "code_execution_20260120" or "code_execution_20260521"`

                        - `"direct"`

                        - `"code_execution_20250825"`

                        - `"code_execution_20260120"`

                        - `"code_execution_20260521"`

                      - `cache_control: optional BetaCacheControlEphemeral or null`

                        Create a cache control breakpoint at this content block.

                      - `defer_loading: optional boolean`

                        If true, tool will not be included in initial system prompt. Only loaded when returned via tool_reference from tool search.

                      - `strict: optional boolean`

                        When true, guarantees schema validation on tool names and inputs

                    - `BetaBrowserToolset20260801 object`

                      The browser toolset: a single `tools[]` entry (carrying no
                      `name`) that declares the browser tool family. The model is served
                      the family's tool with any members disabled via `configs` removed
                      from its schema.

                      - `type: "browser_toolset_20260801"`

                      - `cache_control: optional BetaCacheControlEphemeral or null`

                        Create a cache control breakpoint at this content block.

                      - `configs: optional BetaBrowserToolsetConfigs or null`

                        Sparse per-member overrides, keyed by member name. Absent, null, and {} are equivalent; a member's defaults apply wherever its key is absent.

                        - `type: optional BetaBrowserTypeConfig or null`

                          `type`'s config overrides.

                          - `defer_loading: optional boolean or null`

                            Defer loading for this member. Must resolve to the same value on every enabled member of the toolset.

                          - `enabled: optional boolean or null`

                            Whether this member is offered to the model. Default is per member, per the toolset's documentation. A member whose enabled resolves false is withheld from the served schema.

                        - `close_tab: optional BetaBrowserCloseTabConfig or null`

                          `close_tab`'s config overrides.

                          - `defer_loading: optional boolean or null`

                            Defer loading for this member. Must resolve to the same value on every enabled member of the toolset.

                          - `enabled: optional boolean or null`

                            Whether this member is offered to the model. Default is per member, per the toolset's documentation. A member whose enabled resolves false is withheld from the served schema.

                        - `double_click: optional BetaBrowserDoubleClickConfig or null`

                          `double_click`'s config overrides.

                          - `defer_loading: optional boolean or null`

                            Defer loading for this member. Must resolve to the same value on every enabled member of the toolset.

                          - `enabled: optional boolean or null`

                            Whether this member is offered to the model. Default is per member, per the toolset's documentation. A member whose enabled resolves false is withheld from the served schema.

                        - `file_upload: optional BetaBrowserFileUploadConfig or null`

                          `file_upload`'s config overrides.

                          - `defer_loading: optional boolean or null`

                            Defer loading for this member. Must resolve to the same value on every enabled member of the toolset.

                          - `enabled: optional boolean or null`

                            Whether this member is offered to the model. Default is per member, per the toolset's documentation. A member whose enabled resolves false is withheld from the served schema.

                        - `find: optional BetaBrowserFindConfig or null`

                          `find`'s config overrides.

                          - `defer_loading: optional boolean or null`

                            Defer loading for this member. Must resolve to the same value on every enabled member of the toolset.

                          - `enabled: optional boolean or null`

                            Whether this member is offered to the model. Default is per member, per the toolset's documentation. A member whose enabled resolves false is withheld from the served schema.

                        - `form_input: optional BetaBrowserFormInputConfig or null`

                          `form_input`'s config overrides.

                          - `defer_loading: optional boolean or null`

                            Defer loading for this member. Must resolve to the same value on every enabled member of the toolset.

                          - `enabled: optional boolean or null`

                            Whether this member is offered to the model. Default is per member, per the toolset's documentation. A member whose enabled resolves false is withheld from the served schema.

                        - `get_page_text: optional BetaBrowserGetPageTextConfig or null`

                          `get_page_text`'s config overrides.

                          - `defer_loading: optional boolean or null`

                            Defer loading for this member. Must resolve to the same value on every enabled member of the toolset.

                          - `enabled: optional boolean or null`

                            Whether this member is offered to the model. Default is per member, per the toolset's documentation. A member whose enabled resolves false is withheld from the served schema.

                        - `hold_key: optional BetaBrowserHoldKeyConfig or null`

                          `hold_key`'s config overrides.

                          - `defer_loading: optional boolean or null`

                            Defer loading for this member. Must resolve to the same value on every enabled member of the toolset.

                          - `enabled: optional boolean or null`

                            Whether this member is offered to the model. Default is per member, per the toolset's documentation. A member whose enabled resolves false is withheld from the served schema.

                        - `hover: optional BetaBrowserHoverConfig or null`

                          `hover`'s config overrides.

                          - `defer_loading: optional boolean or null`

                            Defer loading for this member. Must resolve to the same value on every enabled member of the toolset.

                          - `enabled: optional boolean or null`

                            Whether this member is offered to the model. Default is per member, per the toolset's documentation. A member whose enabled resolves false is withheld from the served schema.

                        - `javascript_exec: optional BetaBrowserJavaScriptExecConfig or null`

                          `javascript_exec`'s config overrides.

                          - `defer_loading: optional boolean or null`

                            Defer loading for this member. Must resolve to the same value on every enabled member of the toolset.

                          - `enabled: optional boolean or null`

                            Whether this member is offered to the model. Default is per member, per the toolset's documentation. A member whose enabled resolves false is withheld from the served schema.

                        - `key: optional BetaBrowserKeyConfig or null`

                          `key`'s config overrides.

                          - `defer_loading: optional boolean or null`

                            Defer loading for this member. Must resolve to the same value on every enabled member of the toolset.

                          - `enabled: optional boolean or null`

                            Whether this member is offered to the model. Default is per member, per the toolset's documentation. A member whose enabled resolves false is withheld from the served schema.

                        - `left_click: optional BetaBrowserLeftClickConfig or null`

                          `left_click`'s config overrides.

                          - `defer_loading: optional boolean or null`

                            Defer loading for this member. Must resolve to the same value on every enabled member of the toolset.

                          - `enabled: optional boolean or null`

                            Whether this member is offered to the model. Default is per member, per the toolset's documentation. A member whose enabled resolves false is withheld from the served schema.

                        - `left_click_drag: optional BetaBrowserLeftClickDragConfig or null`

                          `left_click_drag`'s config overrides.

                          - `defer_loading: optional boolean or null`

                            Defer loading for this member. Must resolve to the same value on every enabled member of the toolset.

                          - `enabled: optional boolean or null`

                            Whether this member is offered to the model. Default is per member, per the toolset's documentation. A member whose enabled resolves false is withheld from the served schema.

                        - `left_mouse_down: optional BetaBrowserLeftMouseDownConfig or null`

                          `left_mouse_down`'s config overrides.

                          - `defer_loading: optional boolean or null`

                            Defer loading for this member. Must resolve to the same value on every enabled member of the toolset.

                          - `enabled: optional boolean or null`

                            Whether this member is offered to the model. Default is per member, per the toolset's documentation. A member whose enabled resolves false is withheld from the served schema.

                        - `left_mouse_up: optional BetaBrowserLeftMouseUpConfig or null`

                          `left_mouse_up`'s config overrides.

                          - `defer_loading: optional boolean or null`

                            Defer loading for this member. Must resolve to the same value on every enabled member of the toolset.

                          - `enabled: optional boolean or null`

                            Whether this member is offered to the model. Default is per member, per the toolset's documentation. A member whose enabled resolves false is withheld from the served schema.

                        - `list_tabs: optional BetaBrowserListTabsConfig or null`

                          `list_tabs`'s config overrides.

                          - `defer_loading: optional boolean or null`

                            Defer loading for this member. Must resolve to the same value on every enabled member of the toolset.

                          - `enabled: optional boolean or null`

                            Whether this member is offered to the model. Default is per member, per the toolset's documentation. A member whose enabled resolves false is withheld from the served schema.

                        - `middle_click: optional BetaBrowserMiddleClickConfig or null`

                          `middle_click`'s config overrides.

                          - `defer_loading: optional boolean or null`

                            Defer loading for this member. Must resolve to the same value on every enabled member of the toolset.

                          - `enabled: optional boolean or null`

                            Whether this member is offered to the model. Default is per member, per the toolset's documentation. A member whose enabled resolves false is withheld from the served schema.

                        - `mouse_move: optional BetaBrowserMouseMoveConfig or null`

                          `mouse_move`'s config overrides.

                          - `defer_loading: optional boolean or null`

                            Defer loading for this member. Must resolve to the same value on every enabled member of the toolset.

                          - `enabled: optional boolean or null`

                            Whether this member is offered to the model. Default is per member, per the toolset's documentation. A member whose enabled resolves false is withheld from the served schema.

                        - `navigate: optional BetaBrowserNavigateConfig or null`

                          `navigate`'s config overrides.

                          - `defer_loading: optional boolean or null`

                            Defer loading for this member. Must resolve to the same value on every enabled member of the toolset.

                          - `enabled: optional boolean or null`

                            Whether this member is offered to the model. Default is per member, per the toolset's documentation. A member whose enabled resolves false is withheld from the served schema.

                        - `new_tab: optional BetaBrowserNewTabConfig or null`

                          `new_tab`'s config overrides.

                          - `defer_loading: optional boolean or null`

                            Defer loading for this member. Must resolve to the same value on every enabled member of the toolset.

                          - `enabled: optional boolean or null`

                            Whether this member is offered to the model. Default is per member, per the toolset's documentation. A member whose enabled resolves false is withheld from the served schema.

                        - `read_console: optional BetaBrowserReadConsoleConfig or null`

                          `read_console`'s config overrides.

                          - `defer_loading: optional boolean or null`

                            Defer loading for this member. Must resolve to the same value on every enabled member of the toolset.

                          - `enabled: optional boolean or null`

                            Whether this member is offered to the model. Default is per member, per the toolset's documentation. A member whose enabled resolves false is withheld from the served schema.

                        - `read_network: optional BetaBrowserReadNetworkConfig or null`

                          `read_network`'s config overrides.

                          - `defer_loading: optional boolean or null`

                            Defer loading for this member. Must resolve to the same value on every enabled member of the toolset.

                          - `enabled: optional boolean or null`

                            Whether this member is offered to the model. Default is per member, per the toolset's documentation. A member whose enabled resolves false is withheld from the served schema.

                        - `read_page: optional BetaBrowserReadPageConfig or null`

                          `read_page`'s config overrides.

                          - `defer_loading: optional boolean or null`

                            Defer loading for this member. Must resolve to the same value on every enabled member of the toolset.

                          - `enabled: optional boolean or null`

                            Whether this member is offered to the model. Default is per member, per the toolset's documentation. A member whose enabled resolves false is withheld from the served schema.

                        - `right_click: optional BetaBrowserRightClickConfig or null`

                          `right_click`'s config overrides.

                          - `defer_loading: optional boolean or null`

                            Defer loading for this member. Must resolve to the same value on every enabled member of the toolset.

                          - `enabled: optional boolean or null`

                            Whether this member is offered to the model. Default is per member, per the toolset's documentation. A member whose enabled resolves false is withheld from the served schema.

                        - `screenshot: optional BetaBrowserScreenshotConfig or null`

                          `screenshot`'s config overrides.

                          - `defer_loading: optional boolean or null`

                            Defer loading for this member. Must resolve to the same value on every enabled member of the toolset.

                          - `enabled: optional boolean or null`

                            Whether this member is offered to the model. Default is per member, per the toolset's documentation. A member whose enabled resolves false is withheld from the served schema.

                        - `scroll: optional BetaBrowserScrollConfig or null`

                          `scroll`'s config overrides.

                          - `defer_loading: optional boolean or null`

                            Defer loading for this member. Must resolve to the same value on every enabled member of the toolset.

                          - `enabled: optional boolean or null`

                            Whether this member is offered to the model. Default is per member, per the toolset's documentation. A member whose enabled resolves false is withheld from the served schema.

                        - `scroll_to: optional BetaBrowserScrollToConfig or null`

                          `scroll_to`'s config overrides.

                          - `defer_loading: optional boolean or null`

                            Defer loading for this member. Must resolve to the same value on every enabled member of the toolset.

                          - `enabled: optional boolean or null`

                            Whether this member is offered to the model. Default is per member, per the toolset's documentation. A member whose enabled resolves false is withheld from the served schema.

                        - `switch_tab: optional BetaBrowserSwitchTabConfig or null`

                          `switch_tab`'s config overrides.

                          - `defer_loading: optional boolean or null`

                            Defer loading for this member. Must resolve to the same value on every enabled member of the toolset.

                          - `enabled: optional boolean or null`

                            Whether this member is offered to the model. Default is per member, per the toolset's documentation. A member whose enabled resolves false is withheld from the served schema.

                        - `triple_click: optional BetaBrowserTripleClickConfig or null`

                          `triple_click`'s config overrides.

                          - `defer_loading: optional boolean or null`

                            Defer loading for this member. Must resolve to the same value on every enabled member of the toolset.

                          - `enabled: optional boolean or null`

                            Whether this member is offered to the model. Default is per member, per the toolset's documentation. A member whose enabled resolves false is withheld from the served schema.

                        - `wait: optional BetaBrowserWaitConfig or null`

                          `wait`'s config overrides.

                          - `defer_loading: optional boolean or null`

                            Defer loading for this member. Must resolve to the same value on every enabled member of the toolset.

                          - `enabled: optional boolean or null`

                            Whether this member is offered to the model. Default is per member, per the toolset's documentation. A member whose enabled resolves false is withheld from the served schema.

                        - `zoom: optional BetaBrowserZoomConfig or null`

                          `zoom`'s config overrides.

                          - `defer_loading: optional boolean or null`

                            Defer loading for this member. Must resolve to the same value on every enabled member of the toolset.

                          - `enabled: optional boolean or null`

                            Whether this member is offered to the model. Default is per member, per the toolset's documentation. A member whose enabled resolves false is withheld from the served schema.

                    - `BetaToolComputerUse20241022 object`

                      - `type: "computer_20241022"`

                      - `display_height_px: number`

                        The height of the display in pixels.

                        minimum: 1

                      - `display_width_px: number`

                        The width of the display in pixels.

                        minimum: 1

                      - `name: "computer"`

                        Name of the tool.

                        This is how the tool will be called by the model and in `tool_use` blocks.

                      - `allowed_callers: optional array of "direct" or "code_execution_20250825" or "code_execution_20260120" or "code_execution_20260521"`

                        - `"direct"`

                        - `"code_execution_20250825"`

                        - `"code_execution_20260120"`

                        - `"code_execution_20260521"`

                      - `cache_control: optional BetaCacheControlEphemeral or null`

                        Create a cache control breakpoint at this content block.

                      - `defer_loading: optional boolean`

                        If true, tool will not be included in initial system prompt. Only loaded when returned via tool_reference from tool search.

                      - `display_number: optional number or null`

                        The X11 display number (e.g. 0, 1) for the display.

                        minimum: 0

                      - `input_examples: optional array of map[unknown]`

                      - `strict: optional boolean`

                        When true, guarantees schema validation on tool names and inputs

                    - `BetaMemoryTool20250818 object`

                      - `type: "memory_20250818"`

                      - `name: "memory"`

                        Name of the tool.

                        This is how the tool will be called by the model and in `tool_use` blocks.

                      - `allowed_callers: optional array of "direct" or "code_execution_20250825" or "code_execution_20260120" or "code_execution_20260521"`

                        - `"direct"`

                        - `"code_execution_20250825"`

                        - `"code_execution_20260120"`

                        - `"code_execution_20260521"`

                      - `cache_control: optional BetaCacheControlEphemeral or null`

                        Create a cache control breakpoint at this content block.

                      - `defer_loading: optional boolean`

                        If true, tool will not be included in initial system prompt. Only loaded when returned via tool_reference from tool search.

                      - `input_examples: optional array of map[unknown]`

                      - `strict: optional boolean`

                        When true, guarantees schema validation on tool names and inputs

                    - `BetaToolComputerUse20250124 object`

                      - `type: "computer_20250124"`

                      - `display_height_px: number`

                        The height of the display in pixels.

                        minimum: 1

                      - `display_width_px: number`

                        The width of the display in pixels.

                        minimum: 1

                      - `name: "computer"`

                        Name of the tool.

                        This is how the tool will be called by the model and in `tool_use` blocks.

                      - `allowed_callers: optional array of "direct" or "code_execution_20250825" or "code_execution_20260120" or "code_execution_20260521"`

                        - `"direct"`

                        - `"code_execution_20250825"`

                        - `"code_execution_20260120"`

                        - `"code_execution_20260521"`

                      - `cache_control: optional BetaCacheControlEphemeral or null`

                        Create a cache control breakpoint at this content block.

                      - `defer_loading: optional boolean`

                        If true, tool will not be included in initial system prompt. Only loaded when returned via tool_reference from tool search.

                      - `display_number: optional number or null`

                        The X11 display number (e.g. 0, 1) for the display.

                        minimum: 0

                      - `input_examples: optional array of map[unknown]`

                      - `strict: optional boolean`

                        When true, guarantees schema validation on tool names and inputs

                    - `BetaToolTextEditor20241022 object`

                      - `type: "text_editor_20241022"`

                      - `name: "str_replace_editor"`

                        Name of the tool.

                        This is how the tool will be called by the model and in `tool_use` blocks.

                      - `allowed_callers: optional array of "direct" or "code_execution_20250825" or "code_execution_20260120" or "code_execution_20260521"`

                        - `"direct"`

                        - `"code_execution_20250825"`

                        - `"code_execution_20260120"`

                        - `"code_execution_20260521"`

                      - `cache_control: optional BetaCacheControlEphemeral or null`

                        Create a cache control breakpoint at this content block.

                      - `defer_loading: optional boolean`

                        If true, tool will not be included in initial system prompt. Only loaded when returned via tool_reference from tool search.

                      - `input_examples: optional array of map[unknown]`

                      - `strict: optional boolean`

                        When true, guarantees schema validation on tool names and inputs

                    - `BetaToolComputerUse20251124 object`

                      - `type: "computer_20251124"`

                      - `display_height_px: number`

                        The height of the display in pixels.

                        minimum: 1

                      - `display_width_px: number`

                        The width of the display in pixels.

                        minimum: 1

                      - `name: "computer"`

                        Name of the tool.

                        This is how the tool will be called by the model and in `tool_use` blocks.

                      - `allowed_callers: optional array of "direct" or "code_execution_20250825" or "code_execution_20260120" or "code_execution_20260521"`

                        - `"direct"`

                        - `"code_execution_20250825"`

                        - `"code_execution_20260120"`

                        - `"code_execution_20260521"`

                      - `cache_control: optional BetaCacheControlEphemeral or null`

                        Create a cache control breakpoint at this content block.

                      - `defer_loading: optional boolean`

                        If true, tool will not be included in initial system prompt. Only loaded when returned via tool_reference from tool search.

                      - `display_number: optional number or null`

                        The X11 display number (e.g. 0, 1) for the display.

                        minimum: 0

                      - `enable_zoom: optional boolean`

                        Whether to enable an action to take a zoomed-in screenshot of the screen.

                      - `input_examples: optional array of map[unknown]`

                      - `strict: optional boolean`

                        When true, guarantees schema validation on tool names and inputs

                    - `BetaComputerToolset20260801 object`

                      The computer toolset: a single `tools[]` entry (carrying no
                      `name`) that declares the computer tool family. The model is
                      served the family's tool with any members disabled via `configs`
                      removed from its schema. Every member is enabled by default, zoom
                      included. The single-tool options `display_number` and
                      `enable_zoom` are not fields of a toolset entry — it carries only
                      `type`, `configs`, and `cache_control`; zoom is controlled
                      via `configs.zoom.enabled`.

                      - `type: "computer_toolset_20260801"`

                      - `cache_control: optional BetaCacheControlEphemeral or null`

                        Create a cache control breakpoint at this content block.

                      - `configs: optional BetaComputerToolsetConfigs or null`

                        Sparse per-member overrides, keyed by member name. Absent, null, and {} are equivalent; a member's defaults apply wherever its key is absent.

                        - `type: optional BetaComputerTypeConfig or null`

                          `type`'s config overrides.

                          - `defer_loading: optional boolean or null`

                            Defer loading for this member. Must resolve to the same value on every enabled member of the toolset.

                          - `enabled: optional boolean or null`

                            Whether this member is offered to the model. Default is per member, per the toolset's documentation. A member whose enabled resolves false is withheld from the served schema.

                        - `cursor_position: optional BetaComputerCursorPositionConfig or null`

                          `cursor_position`'s config overrides.

                          - `defer_loading: optional boolean or null`

                            Defer loading for this member. Must resolve to the same value on every enabled member of the toolset.

                          - `enabled: optional boolean or null`

                            Whether this member is offered to the model. Default is per member, per the toolset's documentation. A member whose enabled resolves false is withheld from the served schema.

                        - `double_click: optional BetaComputerDoubleClickConfig or null`

                          `double_click`'s config overrides.

                          - `defer_loading: optional boolean or null`

                            Defer loading for this member. Must resolve to the same value on every enabled member of the toolset.

                          - `enabled: optional boolean or null`

                            Whether this member is offered to the model. Default is per member, per the toolset's documentation. A member whose enabled resolves false is withheld from the served schema.

                        - `hold_key: optional BetaComputerHoldKeyConfig or null`

                          `hold_key`'s config overrides.

                          - `defer_loading: optional boolean or null`

                            Defer loading for this member. Must resolve to the same value on every enabled member of the toolset.

                          - `enabled: optional boolean or null`

                            Whether this member is offered to the model. Default is per member, per the toolset's documentation. A member whose enabled resolves false is withheld from the served schema.

                        - `key: optional BetaComputerKeyConfig or null`

                          `key`'s config overrides.

                          - `defer_loading: optional boolean or null`

                            Defer loading for this member. Must resolve to the same value on every enabled member of the toolset.

                          - `enabled: optional boolean or null`

                            Whether this member is offered to the model. Default is per member, per the toolset's documentation. A member whose enabled resolves false is withheld from the served schema.

                        - `left_click: optional BetaComputerLeftClickConfig or null`

                          `left_click`'s config overrides.

                          - `defer_loading: optional boolean or null`

                            Defer loading for this member. Must resolve to the same value on every enabled member of the toolset.

                          - `enabled: optional boolean or null`

                            Whether this member is offered to the model. Default is per member, per the toolset's documentation. A member whose enabled resolves false is withheld from the served schema.

                        - `left_click_drag: optional BetaComputerLeftClickDragConfig or null`

                          `left_click_drag`'s config overrides.

                          - `defer_loading: optional boolean or null`

                            Defer loading for this member. Must resolve to the same value on every enabled member of the toolset.

                          - `enabled: optional boolean or null`

                            Whether this member is offered to the model. Default is per member, per the toolset's documentation. A member whose enabled resolves false is withheld from the served schema.

                        - `left_mouse_down: optional BetaComputerLeftMouseDownConfig or null`

                          `left_mouse_down`'s config overrides.

                          - `defer_loading: optional boolean or null`

                            Defer loading for this member. Must resolve to the same value on every enabled member of the toolset.

                          - `enabled: optional boolean or null`

                            Whether this member is offered to the model. Default is per member, per the toolset's documentation. A member whose enabled resolves false is withheld from the served schema.

                        - `left_mouse_up: optional BetaComputerLeftMouseUpConfig or null`

                          `left_mouse_up`'s config overrides.

                          - `defer_loading: optional boolean or null`

                            Defer loading for this member. Must resolve to the same value on every enabled member of the toolset.

                          - `enabled: optional boolean or null`

                            Whether this member is offered to the model. Default is per member, per the toolset's documentation. A member whose enabled resolves false is withheld from the served schema.

                        - `middle_click: optional BetaComputerMiddleClickConfig or null`

                          `middle_click`'s config overrides.

                          - `defer_loading: optional boolean or null`

                            Defer loading for this member. Must resolve to the same value on every enabled member of the toolset.

                          - `enabled: optional boolean or null`

                            Whether this member is offered to the model. Default is per member, per the toolset's documentation. A member whose enabled resolves false is withheld from the served schema.

                        - `mouse_move: optional BetaComputerMouseMoveConfig or null`

                          `mouse_move`'s config overrides.

                          - `defer_loading: optional boolean or null`

                            Defer loading for this member. Must resolve to the same value on every enabled member of the toolset.

                          - `enabled: optional boolean or null`

                            Whether this member is offered to the model. Default is per member, per the toolset's documentation. A member whose enabled resolves false is withheld from the served schema.

                        - `right_click: optional BetaComputerRightClickConfig or null`

                          `right_click`'s config overrides.

                          - `defer_loading: optional boolean or null`

                            Defer loading for this member. Must resolve to the same value on every enabled member of the toolset.

                          - `enabled: optional boolean or null`

                            Whether this member is offered to the model. Default is per member, per the toolset's documentation. A member whose enabled resolves false is withheld from the served schema.

                        - `screenshot: optional BetaComputerScreenshotConfig or null`

                          `screenshot`'s config overrides.

                          - `defer_loading: optional boolean or null`

                            Defer loading for this member. Must resolve to the same value on every enabled member of the toolset.

                          - `enabled: optional boolean or null`

                            Whether this member is offered to the model. Default is per member, per the toolset's documentation. A member whose enabled resolves false is withheld from the served schema.

                        - `scroll: optional BetaComputerScrollConfig or null`

                          `scroll`'s config overrides.

                          - `defer_loading: optional boolean or null`

                            Defer loading for this member. Must resolve to the same value on every enabled member of the toolset.

                          - `enabled: optional boolean or null`

                            Whether this member is offered to the model. Default is per member, per the toolset's documentation. A member whose enabled resolves false is withheld from the served schema.

                        - `triple_click: optional BetaComputerTripleClickConfig or null`

                          `triple_click`'s config overrides.

                          - `defer_loading: optional boolean or null`

                            Defer loading for this member. Must resolve to the same value on every enabled member of the toolset.

                          - `enabled: optional boolean or null`

                            Whether this member is offered to the model. Default is per member, per the toolset's documentation. A member whose enabled resolves false is withheld from the served schema.

                        - `wait: optional BetaComputerWaitConfig or null`

                          `wait`'s config overrides.

                          - `defer_loading: optional boolean or null`

                            Defer loading for this member. Must resolve to the same value on every enabled member of the toolset.

                          - `enabled: optional boolean or null`

                            Whether this member is offered to the model. Default is per member, per the toolset's documentation. A member whose enabled resolves false is withheld from the served schema.

                        - `zoom: optional BetaComputerZoomConfig or null`

                          `zoom`'s config overrides.

                          - `defer_loading: optional boolean or null`

                            Defer loading for this member. Must resolve to the same value on every enabled member of the toolset.

                          - `enabled: optional boolean or null`

                            Whether this member is offered to the model. Default is per member, per the toolset's documentation. A member whose enabled resolves false is withheld from the served schema.

                    - `BetaToolTextEditor20250124 object`

                      - `type: "text_editor_20250124"`

                      - `name: "str_replace_editor"`

                        Name of the tool.

                        This is how the tool will be called by the model and in `tool_use` blocks.

                      - `allowed_callers: optional array of "direct" or "code_execution_20250825" or "code_execution_20260120" or "code_execution_20260521"`

                        - `"direct"`

                        - `"code_execution_20250825"`

                        - `"code_execution_20260120"`

                        - `"code_execution_20260521"`

                      - `cache_control: optional BetaCacheControlEphemeral or null`

                        Create a cache control breakpoint at this content block.

                      - `defer_loading: optional boolean`

                        If true, tool will not be included in initial system prompt. Only loaded when returned via tool_reference from tool search.

                      - `input_examples: optional array of map[unknown]`

                      - `strict: optional boolean`

                        When true, guarantees schema validation on tool names and inputs

                    - `BetaToolTextEditor20250429 object`

                      - `type: "text_editor_20250429"`

                      - `name: "str_replace_based_edit_tool"`

                        Name of the tool.

                        This is how the tool will be called by the model and in `tool_use` blocks.

                      - `allowed_callers: optional array of "direct" or "code_execution_20250825" or "code_execution_20260120" or "code_execution_20260521"`

                        - `"direct"`

                        - `"code_execution_20250825"`

                        - `"code_execution_20260120"`

                        - `"code_execution_20260521"`

                      - `cache_control: optional BetaCacheControlEphemeral or null`

                        Create a cache control breakpoint at this content block.

                      - `defer_loading: optional boolean`

                        If true, tool will not be included in initial system prompt. Only loaded when returned via tool_reference from tool search.

                      - `input_examples: optional array of map[unknown]`

                      - `strict: optional boolean`

                        When true, guarantees schema validation on tool names and inputs

                    - `BetaToolTextEditor20250728 object`

                      - `type: "text_editor_20250728"`

                      - `name: "str_replace_based_edit_tool"`

                        Name of the tool.

                        This is how the tool will be called by the model and in `tool_use` blocks.

                      - `allowed_callers: optional array of "direct" or "code_execution_20250825" or "code_execution_20260120" or "code_execution_20260521"`

                        - `"direct"`

                        - `"code_execution_20250825"`

                        - `"code_execution_20260120"`

                        - `"code_execution_20260521"`

                      - `cache_control: optional BetaCacheControlEphemeral or null`

                        Create a cache control breakpoint at this content block.

                      - `defer_loading: optional boolean`

                        If true, tool will not be included in initial system prompt. Only loaded when returned via tool_reference from tool search.

                      - `input_examples: optional array of map[unknown]`

                      - `max_characters: optional number or null`

                        Maximum number of characters to display when viewing a file. If not specified, defaults to displaying the full file.

                        minimum: 1

                      - `strict: optional boolean`

                        When true, guarantees schema validation on tool names and inputs

                    - `BetaWebSearchTool20250305 object`

                      - `type: "web_search_20250305"`

                      - `name: "web_search"`

                        Name of the tool.

                        This is how the tool will be called by the model and in `tool_use` blocks.

                      - `allowed_callers: optional array of "direct" or "code_execution_20250825" or "code_execution_20260120" or "code_execution_20260521"`

                        - `"direct"`

                        - `"code_execution_20250825"`

                        - `"code_execution_20260120"`

                        - `"code_execution_20260521"`

                      - `allowed_domains: optional array of string or null`

                        If provided, only these domains will be included in results. Cannot be used alongside `blocked_domains`.

                      - `blocked_domains: optional array of string or null`

                        If provided, these domains will never appear in results. Cannot be used alongside `allowed_domains`.

                      - `cache_control: optional BetaCacheControlEphemeral or null`

                        Create a cache control breakpoint at this content block.

                      - `defer_loading: optional boolean`

                        If true, tool will not be included in initial system prompt. Only loaded when returned via tool_reference from tool search.

                      - `max_uses: optional number or null`

                        Maximum number of times the tool can be used in the API request.

                        minimum: 1

                      - `strict: optional boolean`

                        When true, guarantees schema validation on tool names and inputs

                      - `user_location: optional BetaUserLocation or null`

                        Parameters for the user's location. Used to provide more relevant search results.

                        - `type: "approximate"`

                        - `city: optional string or null`

                          The city of the user.

                          minLength: 1, maxLength: 255

                        - `country: optional string or null`

                          The two letter [ISO country code](https://en.wikipedia.org/wiki/ISO_3166-1_alpha-2) of the user.

                          minLength: 2, maxLength: 2

                        - `region: optional string or null`

                          The region of the user.

                          minLength: 1, maxLength: 255

                        - `timezone: optional string or null`

                          The [IANA timezone](https://nodatime.org/TimeZones) of the user.

                          minLength: 1, maxLength: 255

                    - `BetaWebFetchTool20250910 object`

                      - `type: "web_fetch_20250910"`

                      - `name: "web_fetch"`

                        Name of the tool.

                        This is how the tool will be called by the model and in `tool_use` blocks.

                      - `allowed_callers: optional array of "direct" or "code_execution_20250825" or "code_execution_20260120" or "code_execution_20260521"`

                        - `"direct"`

                        - `"code_execution_20250825"`

                        - `"code_execution_20260120"`

                        - `"code_execution_20260521"`

                      - `allowed_domains: optional array of string or null`

                        List of domains to allow fetching from

                      - `blocked_domains: optional array of string or null`

                        List of domains to block fetching from

                      - `cache_control: optional BetaCacheControlEphemeral or null`

                        Create a cache control breakpoint at this content block.

                      - `citations: optional BetaCitationsConfigParam or null`

                        Citations configuration for fetched documents. Citations are disabled by default.

                      - `defer_loading: optional boolean`

                        If true, tool will not be included in initial system prompt. Only loaded when returned via tool_reference from tool search.

                      - `max_content_tokens: optional number or null`

                        Maximum number of tokens used by including web page text content in the context. The limit is approximate and does not apply to binary content such as PDFs.

                        minimum: 1

                      - `max_uses: optional number or null`

                        Maximum number of times the tool can be used in the API request.

                        minimum: 1

                      - `strict: optional boolean`

                        When true, guarantees schema validation on tool names and inputs

                      - `url_sources: optional BetaWebFetchURLSources or null`

                        Which sources contribute to the set of URLs the tool may fetch. Omitted means every source.

                        - `client_tool_results: optional BetaWebFetchURLSourceAll or BetaWebFetchURLSourceNone or BetaWebFetchURLSourceOnly or BetaWebFetchURLSourceExcept`

                          Which client tools' results contribute fetchable URLs: "all", "none", or an only or except list of client tool names from tools[].

                          - `BetaWebFetchURLSourceAll object`

                            The `url_sources` variant under which a source contributes in
                            full: every result of the tool filter's source, or all user input.

                            - `type: "all"`

                          - `BetaWebFetchURLSourceNone object`

                            The `url_sources` variant under which a source contributes nothing:
                            no result of the tool filter's source, or no user input.

                            - `type: "none"`

                          - `BetaWebFetchURLSourceOnly object`

                            The tool filter variant under which only the named tools' results
                            contribute.

                            - `type: "only"`

                            - `tools: array of BetaWebFetchURLSourceToolReference`

                              - `type: "tool_reference"`

                              - `name: string`

                          - `BetaWebFetchURLSourceExcept object`

                            The tool filter variant under which every result but the named
                            tools' contributes.

                            - `type: "except"`

                            - `tools: array of BetaWebFetchURLSourceToolReference`

                              - `type: "tool_reference"`

                              - `name: string`

                        - `server_tool_results: optional BetaWebFetchURLSourceAll or BetaWebFetchURLSourceNone or BetaWebFetchURLSourceOnly or BetaWebFetchURLSourceExcept`

                          Which server tools' results contribute fetchable URLs: "all", "none", or an only or except list of server tool names from tools[]; only web_search and web_fetch results ever contribute.

                          - `BetaWebFetchURLSourceAll object`

                            The `url_sources` variant under which a source contributes in
                            full: every result of the tool filter's source, or all user input.

                          - `BetaWebFetchURLSourceNone object`

                            The `url_sources` variant under which a source contributes nothing:
                            no result of the tool filter's source, or no user input.

                          - `BetaWebFetchURLSourceOnly object`

                            The tool filter variant under which only the named tools' results
                            contribute.

                          - `BetaWebFetchURLSourceExcept object`

                            The tool filter variant under which every result but the named
                            tools' contributes.

                        - `user_input: optional BetaWebFetchURLSourceAll or BetaWebFetchURLSourceNone`

                          Whether URLs in user messages are fetchable: "all" or "none".

                          - `BetaWebFetchURLSourceAll object`

                            The `url_sources` variant under which a source contributes in
                            full: every result of the tool filter's source, or all user input.

                          - `BetaWebFetchURLSourceNone object`

                            The `url_sources` variant under which a source contributes nothing:
                            no result of the tool filter's source, or no user input.

                    - `BetaWebSearchTool20260209 object`

                      - `type: "web_search_20260209"`

                      - `name: "web_search"`

                        Name of the tool.

                        This is how the tool will be called by the model and in `tool_use` blocks.

                      - `allowed_callers: optional array of "direct" or "code_execution_20250825" or "code_execution_20260120" or "code_execution_20260521"`

                        - `"direct"`

                        - `"code_execution_20250825"`

                        - `"code_execution_20260120"`

                        - `"code_execution_20260521"`

                      - `allowed_domains: optional array of string or null`

                        If provided, only these domains will be included in results. Cannot be used alongside `blocked_domains`.

                      - `blocked_domains: optional array of string or null`

                        If provided, these domains will never appear in results. Cannot be used alongside `allowed_domains`.

                      - `cache_control: optional BetaCacheControlEphemeral or null`

                        Create a cache control breakpoint at this content block.

                      - `defer_loading: optional boolean`

                        If true, tool will not be included in initial system prompt. Only loaded when returned via tool_reference from tool search.

                      - `max_uses: optional number or null`

                        Maximum number of times the tool can be used in the API request.

                        minimum: 1

                      - `strict: optional boolean`

                        When true, guarantees schema validation on tool names and inputs

                      - `user_location: optional BetaUserLocation or null`

                        Parameters for the user's location. Used to provide more relevant search results.

                    - `BetaWebFetchTool20260209 object`

                      - `type: "web_fetch_20260209"`

                      - `name: "web_fetch"`

                        Name of the tool.

                        This is how the tool will be called by the model and in `tool_use` blocks.

                      - `allowed_callers: optional array of "direct" or "code_execution_20250825" or "code_execution_20260120" or "code_execution_20260521"`

                        - `"direct"`

                        - `"code_execution_20250825"`

                        - `"code_execution_20260120"`

                        - `"code_execution_20260521"`

                      - `allowed_domains: optional array of string or null`

                        List of domains to allow fetching from

                      - `blocked_domains: optional array of string or null`

                        List of domains to block fetching from

                      - `cache_control: optional BetaCacheControlEphemeral or null`

                        Create a cache control breakpoint at this content block.

                      - `citations: optional BetaCitationsConfigParam or null`

                        Citations configuration for fetched documents. Citations are disabled by default.

                      - `defer_loading: optional boolean`

                        If true, tool will not be included in initial system prompt. Only loaded when returned via tool_reference from tool search.

                      - `max_content_tokens: optional number or null`

                        Maximum number of tokens used by including web page text content in the context. The limit is approximate and does not apply to binary content such as PDFs.

                        minimum: 1

                      - `max_uses: optional number or null`

                        Maximum number of times the tool can be used in the API request.

                        minimum: 1

                      - `strict: optional boolean`

                        When true, guarantees schema validation on tool names and inputs

                      - `url_sources: optional BetaWebFetchURLSources or null`

                        Which sources contribute to the set of URLs the tool may fetch. Omitted means every source.

                    - `BetaWebFetchTool20260309 object`

                      Web fetch tool with use_cache parameter for bypassing cached content.

                      - `type: "web_fetch_20260309"`

                      - `name: "web_fetch"`

                        Name of the tool.

                        This is how the tool will be called by the model and in `tool_use` blocks.

                      - `allowed_callers: optional array of "direct" or "code_execution_20250825" or "code_execution_20260120" or "code_execution_20260521"`

                        - `"direct"`

                        - `"code_execution_20250825"`

                        - `"code_execution_20260120"`

                        - `"code_execution_20260521"`

                      - `allowed_domains: optional array of string or null`

                        List of domains to allow fetching from

                      - `blocked_domains: optional array of string or null`

                        List of domains to block fetching from

                      - `cache_control: optional BetaCacheControlEphemeral or null`

                        Create a cache control breakpoint at this content block.

                      - `citations: optional BetaCitationsConfigParam or null`

                        Citations configuration for fetched documents. Citations are disabled by default.

                      - `defer_loading: optional boolean`

                        If true, tool will not be included in initial system prompt. Only loaded when returned via tool_reference from tool search.

                      - `max_content_tokens: optional number or null`

                        Maximum number of tokens used by including web page text content in the context. The limit is approximate and does not apply to binary content such as PDFs.

                        minimum: 1

                      - `max_uses: optional number or null`

                        Maximum number of times the tool can be used in the API request.

                        minimum: 1

                      - `strict: optional boolean`

                        When true, guarantees schema validation on tool names and inputs

                      - `url_sources: optional BetaWebFetchURLSources or null`

                        Which sources contribute to the set of URLs the tool may fetch. Omitted means every source.

                      - `use_cache: optional boolean`

                        Whether to use cached content. Set to false to bypass the cache and fetch fresh content. Only set to false when the user explicitly requests fresh content or when fetching rapidly-changing sources.

                    - `BetaWebSearchTool20260318 object`

                      - `type: "web_search_20260318"`

                      - `name: "web_search"`

                        Name of the tool.

                        This is how the tool will be called by the model and in `tool_use` blocks.

                      - `allowed_callers: optional array of "direct" or "code_execution_20250825" or "code_execution_20260120" or "code_execution_20260521"`

                        - `"direct"`

                        - `"code_execution_20250825"`

                        - `"code_execution_20260120"`

                        - `"code_execution_20260521"`

                      - `allowed_domains: optional array of string or null`

                        If provided, only these domains will be included in results. Cannot be used alongside `blocked_domains`.

                      - `blocked_domains: optional array of string or null`

                        If provided, these domains will never appear in results. Cannot be used alongside `allowed_domains`.

                      - `cache_control: optional BetaCacheControlEphemeral or null`

                        Create a cache control breakpoint at this content block.

                      - `defer_loading: optional boolean`

                        If true, tool will not be included in initial system prompt. Only loaded when returned via tool_reference from tool search.

                      - `max_uses: optional number or null`

                        Maximum number of times the tool can be used in the API request.

                        minimum: 1

                      - `response_inclusion: optional "full" or "excluded"`

                        How this tool's result blocks appear in the API response when the result was consumed by a completed code_execution call in the same turn. 'full' returns the complete content (default). 'excluded' drops the nested server_tool_use and result block pair entirely. Results from direct calls, or from code_execution calls that paused before completing, are always returned in full so they can be sent back on the next turn.

                        - `"full"`

                        - `"excluded"`

                      - `strict: optional boolean`

                        When true, guarantees schema validation on tool names and inputs

                      - `user_location: optional BetaUserLocation or null`

                        Parameters for the user's location. Used to provide more relevant search results.

                    - `BetaWebFetchTool20260318 object`

                      - `type: "web_fetch_20260318"`

                      - `name: "web_fetch"`

                        Name of the tool.

                        This is how the tool will be called by the model and in `tool_use` blocks.

                      - `allowed_callers: optional array of "direct" or "code_execution_20250825" or "code_execution_20260120" or "code_execution_20260521"`

                        - `"direct"`

                        - `"code_execution_20250825"`

                        - `"code_execution_20260120"`

                        - `"code_execution_20260521"`

                      - `allowed_domains: optional array of string or null`

                        List of domains to allow fetching from

                      - `blocked_domains: optional array of string or null`

                        List of domains to block fetching from

                      - `cache_control: optional BetaCacheControlEphemeral or null`

                        Create a cache control breakpoint at this content block.

                      - `citations: optional BetaCitationsConfigParam or null`

                        Citations configuration for fetched documents. Citations are disabled by default.

                      - `defer_loading: optional boolean`

                        If true, tool will not be included in initial system prompt. Only loaded when returned via tool_reference from tool search.

                      - `max_content_tokens: optional number or null`

                        Maximum number of tokens used by including web page text content in the context. The limit is approximate and does not apply to binary content such as PDFs.

                        minimum: 1

                      - `max_uses: optional number or null`

                        Maximum number of times the tool can be used in the API request.

                        minimum: 1

                      - `response_inclusion: optional "full" or "excluded"`

                        How this tool's result blocks appear in the API response when the result was consumed by a completed code_execution call in the same turn. 'full' returns the complete content (default). 'excluded' drops the nested server_tool_use and result block pair entirely. Results from direct calls, or from code_execution calls that paused before completing, are always returned in full so they can be sent back on the next turn.

                        - `"full"`

                        - `"excluded"`

                      - `strict: optional boolean`

                        When true, guarantees schema validation on tool names and inputs

                      - `url_sources: optional BetaWebFetchURLSources or null`

                        Which sources contribute to the set of URLs the tool may fetch. Omitted means every source.

                      - `use_cache: optional boolean`

                        Whether to use cached content. Set to false to bypass the cache and fetch fresh content. Only set to false when the user explicitly requests fresh content or when fetching rapidly-changing sources.

                    - `BetaAdvisorTool20260301 object`

                      - `type: "advisor_20260301"`

                      - `model: Model`

                        The model that will complete your prompt.

                        See [models](https://docs.anthropic.com/en/docs/models-overview) for additional details and options.

                        - `"claude-opus-5-6"`

                          Powerful intelligence for coding, knowledge work, and long-running agents

                        - `"claude-sonnet-5-6"`

                          Efficient model for coding and agents

                        - `"claude-fable-5-2"`

                          Built for the most ambitious work in coding, enterprise workflows, and the sciences

                        - `"claude-mythos-5-2"`

                          Built for the most demanding cybersecurity and life sciences research, available through verification programs

                        - `"claude-haiku-5-5"`

                          Fastest model for high-volume, real-time tasks

                        - `"claude-sonnet-5-5"`

                          Efficient model for coding and agents

                        - `"claude-fable-5-1"`

                          Frontier intelligence for ambitious tasks across coding, scientific discovery, and enterprise workflows

                        - `"claude-opus-5-5"`

                          Powerful intelligence for coding, knowledge work, and long-running agents

                        - `"claude-mythos-5-1"`

                          Our most capable model for cybersecurity and biology research, available through trusted access programs

                        - `"claude-sonnet-5"`

                          Efficient model for coding and agents

                        - `"claude-fable-5"`

                          Next generation of intelligence for the hardest knowledge work and coding problems

                        - `"claude-mythos-5"`

                          Most capable model for cybersecurity and biology research

                        - `"claude-opus-5"`

                          Powerful intelligence for long-running agents and coding

                        - `"claude-opus-4-8"`

                          Powerful intelligence for long-running agents and coding

                        - `"claude-opus-4-7"`

                          Powerful intelligence for long-running agents and coding

                        - `"claude-opus-4-6"`

                          Powerful intelligence for long-running agents and coding

                        - `"claude-sonnet-4-6"`

                          Best combination of speed and intelligence

                        - `"claude-haiku-4-5"`

                        - `"claude-haiku-4-5-20251001"`

                        - `"claude-opus-4-5"`

                          **Deprecated**: Will reach end-of-life on January 22, 2027. Please migrate to claude-opus-5-5. Visit https://docs.anthropic.com/en/docs/resources/model-deprecations for more information.

                          Powerful intelligence for long-running agents and coding

                        - `"claude-opus-4-5-20251101"`

                          **Deprecated**: Will reach end-of-life on January 22, 2027. Please migrate to claude-opus-5-5. Visit https://docs.anthropic.com/en/docs/resources/model-deprecations for more information.

                          Powerful intelligence for long-running agents and coding

                        - `string`

                      - `name: "advisor"`

                        Name of the tool.

                        This is how the tool will be called by the model and in `tool_use` blocks.

                      - `allowed_callers: optional array of "direct" or "code_execution_20250825" or "code_execution_20260120" or "code_execution_20260521"`

                        - `"direct"`

                        - `"code_execution_20250825"`

                        - `"code_execution_20260120"`

                        - `"code_execution_20260521"`

                      - `cache_control: optional BetaCacheControlEphemeral or null`

                        Create a cache control breakpoint at this content block.

                      - `caching: optional BetaCacheControlEphemeral or null`

                        Caching for the advisor's own prompt. When set, each advisor call writes a cache entry at the given TTL so subsequent calls in the same conversation read the stable prefix. When omitted, the advisor prompt is not cached.

                      - `defer_loading: optional boolean`

                        If true, tool will not be included in initial system prompt. Only loaded when returned via tool_reference from tool search.

                      - `max_tokens: optional number or null`

                        Bounds the advisor's total output (thinking + text) per call. When the advisor hits this cap, the returned advisor_result or advisor_redacted_result block carries stop_reason='max_tokens', and a truncation note is appended to the advice text the worker model sees (inside the encrypted blob in redacted mode). When set, the API also passes the advisor its remaining-token budget, so the advisor shapes its output toward the cap. When omitted, the advisor model's default output cap applies and the API doesn't pass a budget.

                        minimum: 1024

                      - `max_uses: optional number or null`

                        Maximum number of times the tool can be used in the API request.

                        minimum: 1

                      - `strict: optional boolean`

                        When true, guarantees schema validation on tool names and inputs

                    - `BetaToolSearchToolBM25_20251119 object`

                      - `type: "tool_search_tool_bm25_20251119" or "tool_search_tool_bm25"`

                        - `"tool_search_tool_bm25_20251119"`

                        - `"tool_search_tool_bm25"`

                      - `name: "tool_search_tool_bm25"`

                        Name of the tool.

                        This is how the tool will be called by the model and in `tool_use` blocks.

                      - `allowed_callers: optional array of "direct" or "code_execution_20250825" or "code_execution_20260120" or "code_execution_20260521"`

                        - `"direct"`

                        - `"code_execution_20250825"`

                        - `"code_execution_20260120"`

                        - `"code_execution_20260521"`

                      - `cache_control: optional BetaCacheControlEphemeral or null`

                        Create a cache control breakpoint at this content block.

                      - `defer_loading: optional boolean`

                        If true, tool will not be included in initial system prompt. Only loaded when returned via tool_reference from tool search.

                      - `strict: optional boolean`

                        When true, guarantees schema validation on tool names and inputs

                    - `BetaToolSearchToolRegex20251119 object`

                      - `type: "tool_search_tool_regex_20251119" or "tool_search_tool_regex"`

                        - `"tool_search_tool_regex_20251119"`

                        - `"tool_search_tool_regex"`

                      - `name: "tool_search_tool_regex"`

                        Name of the tool.

                        This is how the tool will be called by the model and in `tool_use` blocks.

                      - `allowed_callers: optional array of "direct" or "code_execution_20250825" or "code_execution_20260120" or "code_execution_20260521"`

                        - `"direct"`

                        - `"code_execution_20250825"`

                        - `"code_execution_20260120"`

                        - `"code_execution_20260521"`

                      - `cache_control: optional BetaCacheControlEphemeral or null`

                        Create a cache control breakpoint at this content block.

                      - `defer_loading: optional boolean`

                        If true, tool will not be included in initial system prompt. Only loaded when returned via tool_reference from tool search.

                      - `strict: optional boolean`

                        When true, guarantees schema validation on tool names and inputs

                    - `BetaMCPToolset object`

                      Configuration for a group of tools from an MCP server.

                      Allows configuring enabled status and defer_loading for all tools
                      from an MCP server, with optional per-tool overrides.

                      - `type: "mcp_toolset"`

                      - `mcp_server_name: string`

                        Name of the MCP server to configure tools for

                        minLength: 1, maxLength: 255

                      - `cache_control: optional BetaCacheControlEphemeral or null`

                        Create a cache control breakpoint at this content block.

                      - `configs: optional map[BetaMCPToolConfig] or null`

                        Configuration overrides for specific tools, keyed by tool name

                        - `defer_loading: optional boolean`

                        - `enabled: optional boolean`

                      - `default_config: optional BetaMCPToolDefaultConfig`

                        Default configuration applied to all tools from this server

                        - `defer_loading: optional boolean`

                        - `enabled: optional boolean`

                      - `tools: optional array of BetaMCPToolParam or null`

                        The server's tool listing, pinned: when present, the server is not asked for its tools before sampling and exactly these entries, with `default_config` and `configs` applied, are the toolset's tools. Copy it from the `mcp_tool_listing` block of an earlier response.

                        - `input_schema: map[unknown]`

                          The tool's input schema as the MCP server lists it, verbatim.

                        - `name: string`

                          The tool's name as the MCP server lists it (not prefixed with the server name).

                          minLength: 1

                        - `description: optional string or null`

                          The tool's description as the MCP server lists it.

                    - `BetaWaitTool20261101 object`

                      The tool that the model calls when it has nothing to do until a running
                      tool call has a result.

                      Declare it from the first request of a conversation, so that `tools` does not
                      change midway. A request must declare it once `messages` holds a `tool_result`
                      whose `status` is `running`, or a later result for the same call.

                      The API does not wait. After a `wait` call, send your next request when a
                      result is ready, or when any `timeout_seconds` in the `wait` call's input or
                      your `max_wait_seconds` has passed. In that request, answer the `wait` call
                      with a `tool_result` of its own, and send each ready result as a `tool_result`
                      with the `tool_use_id` of the call that it belongs to.

                      - `type: "wait_20261101"`

                      - `name: "wait"`

                        Name of the tool.

                        This is how the tool will be called by the model and in `tool_use` blocks.

                      - `cache_control: optional BetaCacheControlEphemeral or null`

                        Create a cache control breakpoint at this content block.

                      - `max_wait_seconds: optional number`

                        The longest that one wait may last, in seconds. The model is told this limit. The API does not enforce it, so your code must end the wait.

                        minimum: 1, maximum: 86400

              - `cache_control: optional BetaCacheControlEphemeral or null`

                Create a cache control breakpoint at this content block.

            - `BetaRequestToolRemovalBlock object`

              Mid-conversation directive to withdraw a tool.

              `tool` references a tool (or MCP toolset) by name: one declared in the
              request's `tools` or defined earlier in `messages`. It is no longer
              offered to the model from this point in the conversation onward.

              - `type: "tool_removal"`

              - `tool: BetaToolChangeToolReference or BetaToolChangeMCPToolReference or BetaToolChangeMCPToolsetReference`

                - `BetaToolChangeToolReference object`

                  Reference to a single tool, by the name the model uses to call it: a
                  tool declared in `tools` or defined by an earlier `tool_addition`
                  block. Does not accept the composed `{server}_{name}` form the server
                  assigns to MCP-resolved tools; use `mcp_tool_reference` or
                  `mcp_toolset_reference` for those.

                - `BetaToolChangeMCPToolReference object`

                  Reference to a single MCP tool by its server and remote name; the
                  same `server_name`/`name` pair `mcp_tool_use` carries.

                - `BetaToolChangeMCPToolsetReference object`

                  Reference to every tool in the named MCP server's toolset.

              - `cache_control: optional BetaCacheControlEphemeral or null`

                Create a cache control breakpoint at this content block.

        - `BetaRequestToolAdditionBlock object`

          Mid-conversation directive to make a tool available.

          `tool` is a reference to a tool (or MCP toolset) declared in the
          request's `tools`. Under the `inline-tools-2026-09-15` beta it may
          instead be a reference to a tool defined earlier in `messages`, or a
          `tool_definition` object that carries an inline tool definition in
          `definition` (the same object a `tools` entry holds). An `mcp_toolset`
          definition also requires `mcp-client-2026-09-15` or a later MCP beta. The tool is
          offered to the model from this point in the conversation onward.

        - `BetaRequestToolRemovalBlock object`

          Mid-conversation directive to withdraw a tool.

          `tool` references a tool (or MCP toolset) by name: one declared in the
          request's `tools` or defined earlier in `messages`. It is no longer
          offered to the model from this point in the conversation onward.

        - `BetaMCPToolListingBlockParam object`

          The tool listing an MCP server returned while an earlier response was
          produced, as that response carried it. Send the assistant message back
          unchanged, this block included, and the server uses this listing for the
          matching `mcp_toolset` instead of asking the MCP server again.

          - `type: "mcp_tool_listing"`

          - `mcp_server_name: string`

            The name of the MCP server this listing came from, as `mcp_servers` declares it.

            minLength: 1, maxLength: 255

          - `tools: array of BetaMCPToolParam`

            The server's tools, exactly as the response listed them.

            - `input_schema: map[unknown]`

              The tool's input schema as the MCP server lists it, verbatim.

            - `name: string`

              The tool's name as the MCP server lists it (not prefixed with the server name).

              minLength: 1

            - `description: optional string or null`

              The tool's description as the MCP server lists it.

        - `BetaFallbackBlockParam object`

          A `fallback` block echoed back from a prior response.

          Accepted in `messages[].content` and not rendered into the prompt; not
          validated against the request's `fallbacks` chain or top-level `model`.

          When you send the assistant turn back, keep this block in its
          original position. The block marks the boundary between content produced
          before and after a fallback hop, and the server relies on that boundary
          to validate the turn: when thinking runs flank the boundary, omitting
          the block merges them into one span the server cannot validate (the
          request is rejected), and moving it into the middle of a single run is
          likewise rejected; between non-thinking blocks the block's placement has
          no effect on thinking validation.

          Some blocks from before the turn's final `fallback` block must be left
          out when you send the turn back, and no `tool_result` is sent for a
          `tool_use` block you left out.

          See the [refusals and fallback guide](https://platform.claude.com/docs/en/build-with-claude/refusals-and-fallback?sdk=http#continuing-the-conversation) to learn which blocks to keep.

          - `type: "fallback"`

          - `from: BetaFallbackInfoParam`

            Identifies one hop of a fallback transition.

            - `model: Model`

              The model that will complete your prompt.

              See [models](https://docs.anthropic.com/en/docs/models-overview) for additional details and options.

          - `to: BetaFallbackInfoParam`

            Identifies one hop of a fallback transition.

          - `trigger: optional unknown`

            The response block's `trigger`, echoed verbatim. Accepted and ignored by the server; any object or `null` is allowed.

    - `role: "user"`

  - `BetaAssistantMessageParam object`

    - `content: BetaMessageContentParam`

    - `role: "assistant"`

  - `BetaSystemMessageParam object`

    - `role: "system"`

    - `clear_at: optional "next_user_message" or "never" or null`

      How long this system message's text stays in front of the model. `"never"` (the default) renders it on every request that includes it. `"next_user_message"` renders it only for the user turn it follows: once a later `role: "user"` message exists in `messages` the message stays in the array (send it unchanged) but is no longer shown to the model. Only permitted on `role: "system"` messages.

      - `"next_user_message"`

      - `"never"`

    - `content: optional string or array of BetaTextBlockParam or BetaRequestToolAdditionBlock or BetaRequestToolRemovalBlock`

      - `string`

      - `Blocks = array of BetaTextBlockParam or BetaRequestToolAdditionBlock or BetaRequestToolRemovalBlock`

        - `BetaTextBlockParam object`

        - `BetaRequestToolAdditionBlock object`

          Mid-conversation directive to make a tool available.

          `tool` is a reference to a tool (or MCP toolset) declared in the
          request's `tools`. Under the `inline-tools-2026-09-15` beta it may
          instead be a reference to a tool defined earlier in `messages`, or a
          `tool_definition` object that carries an inline tool definition in
          `definition` (the same object a `tools` entry holds). An `mcp_toolset`
          definition also requires `mcp-client-2026-09-15` or a later MCP beta. The tool is
          offered to the model from this point in the conversation onward.

        - `BetaRequestToolRemovalBlock object`

          Mid-conversation directive to withdraw a tool.

          `tool` references a tool (or MCP toolset) by name: one declared in the
          request's `tools` or defined earlier in `messages`. It is no longer
          offered to the model from this point in the conversation onward.

    - `output_config: optional BetaSystemMessageOutputConfig or null`

      Per-message output configuration on a role:"system" input message.

      Fields here apply per-turn; `format` remains top-level only. An
      empty `{}` is accepted on a message that carries content; a message
      with neither content nor output_config fields is rejected.

      - `effort: optional "low" or "medium" or "high" or 2 more or null`

        How much effort the model should put into its response. Higher effort levels may result in more thorough analysis but take longer.

        Valid values are `low`, `medium`, `high`, `xhigh`, or `max`.

        - `"low"`

        - `"medium"`

        - `"high"`

        - `"xhigh"`

        - `"max"`

- `model: Model`

  The model that will complete your prompt.

  See [models](https://docs.anthropic.com/en/docs/models-overview) for additional details and options.

- `billing_policy: optional BetaBillingPolicy or null`

  Declares which organization is billed when this body is sent to `/v1/messages`. Accepted here so that you can count the tokens of the exact body you will send, and otherwise ignored: counting tokens bills nobody, so no user profile is required.

  - `type: "billing_policy"`

  - `bill_to: optional BetaBillTo`

    Who is billed. `self`, the default, bills your organization, as if `billing_policy` were omitted. `user_profile` bills the customer behind the user profile the request names; if that customer has not linked an Anthropic organization to the profile, or has not allowed your organization to bill it, the request is rejected rather than billed to you.

    - `"self"`

    - `"user_profile"`

- `cache_control: optional BetaCacheControlEphemeral or null`

  Top-level cache control automatically applies a cache_control marker to the last cacheable block in the request.

- `compaction: optional BetaCompactionConfig or null`

  Compaction configuration.

  When set on `POST /v1/messages`, the request is a compaction request: the conversation in `messages` is summarized and the response holds only the resulting `compaction` block (`stop_reason` `"compaction"`), which later requests send first in `messages` in place of the messages it summarizes. `POST /v1/messages/count_tokens` accepts this parameter and ignores it: the count it returns is for the conversation in `messages` as sent. Cannot be combined with `context_management`.

  - `type: "summarize"`

  - `instructions: optional string or null`

    Replaces the server's default summarization prompt for this request. An empty or whitespace-only value counts as absent.

    maxLength: 16384

- `context_management: optional BetaContextManagementConfig or null`

  Context management configuration.

  This allows you to control how Claude manages context across multiple requests, such as whether to clear function results or not.

  - `edits: optional array of BetaClearToolUses20250919Edit or BetaClearThinking20251015Edit or BetaCompact20260112Edit`

    List of context management edits to apply

    - `BetaClearToolUses20250919Edit object`

      - `type: "clear_tool_uses_20250919"`

      - `clear_at_least: optional BetaInputTokensClearAtLeast or null`

        Minimum number of tokens that must be cleared when triggered. Context will only be modified if at least this many tokens can be removed.

        - `type: "input_tokens"`

        - `value: number`

          minimum: 0

      - `clear_tool_inputs: optional boolean or array of string or null`

        Whether to clear all tool inputs (bool) or specific tool inputs to clear (list)

        - `boolean`

        - `array of string`

      - `exclude_tools: optional array of string or null`

        Tool names whose uses are preserved from clearing

      - `keep: optional BetaToolUsesKeep`

        Number of tool uses to retain in the conversation

        - `type: "tool_uses"`

        - `value: number`

          minimum: 0

      - `trigger: optional BetaInputTokensTrigger or BetaToolUsesTrigger`

        Condition that triggers the context management strategy

        - `BetaInputTokensTrigger object`

          - `type: "input_tokens"`

          - `value: number`

            minimum: 1

        - `BetaToolUsesTrigger object`

          - `type: "tool_uses"`

          - `value: number`

            minimum: 1

    - `BetaClearThinking20251015Edit object`

      - `type: "clear_thinking_20251015"`

      - `keep: optional BetaThinkingTurns or BetaAllThinkingTurns or "all"`

        Number of most recent assistant turns to keep thinking blocks for. Older turns will have their thinking blocks removed.

        - `BetaThinkingTurns object`

          - `type: "thinking_turns"`

          - `value: number`

            minimum: 1

        - `BetaAllThinkingTurns object`

          - `type: "all"`

        - `"all"`

    - `BetaCompact20260112Edit object`

      Automatically compact older context when reaching the configured trigger threshold.

      - `type: "compact_20260112"`

      - `instructions: optional string or null`

        Additional instructions for summarization.

      - `pause_after_compaction: optional boolean`

        Whether to pause after compaction and return the compaction block to the user.

      - `trigger: optional BetaInputTokensTrigger or null`

        When to trigger compaction. Defaults to 150000 input tokens.

- `mcp_servers: optional array of BetaRequestMCPServerURLDefinition`

  MCP servers to be utilized in this request

  maxItems: 20

  - `type: "url"`

  - `name: string`

  - `url: string`

  - `authorization_token: optional string or null`

  - `tool_configuration: optional BetaRequestMCPServerToolConfiguration or null`

    - `allowed_tools: optional array of string or null`

    - `enabled: optional boolean or null`

- `output_config: optional BetaOutputConfig`

  Configuration options for the model's output, such as the output format.

  - `effort: optional "low" or "medium" or "high" or 2 more or null`

    How much effort the model should put into its response. Higher effort levels may result in more thorough analysis but take longer.

    Valid values are `low`, `medium`, `high`, `xhigh`, or `max`.

    - `"low"`

    - `"medium"`

    - `"high"`

    - `"xhigh"`

    - `"max"`

  - `format: optional BetaJSONOutputFormat or null`

    A schema to specify Claude's output format in responses. See [structured outputs](https://platform.claude.com/docs/en/build-with-claude/structured-outputs?sdk=http)

    - `type: "json_schema"`

    - `schema: map[unknown]`

      The JSON schema of the format

  - `task_budget: optional BetaTokenTaskBudget or null`

    Configuration for token budget tracking across contexts.

    - `type: "tokens"`

      The budget type. Currently only 'tokens' is supported.

    - `total: number`

      Total token budget across all contexts in the session.

      minimum: 1024

    - `remaining: optional number or null`

      Remaining tokens in the budget. Use this to track usage across contexts when implementing compaction client-side. Defaults to total if not provided.

      minimum: 0

- `resumption: optional BetaResumptionParam or null`

  Accepted here so that you can count the request that continues a paused turn. The request must match the paused request in the fields that this endpoint accepts. The block that the token stands for is counted. Counting does not use the token up.

  - `BetaResumptionEnabled object`

    Pause the turn at a limit.

    - `type: "enabled"`

    - `token: optional string or null`

      The token in `stop_details.resumption` of the response that this request continues.

  - `BetaResumptionDisabled object`

    End the response at a limit.

    - `type: "disabled"`

- `speed: optional "standard" or "fast" or null`

  The inference speed mode for this request. `"fast"` enables high output-tokens-per-second inference.

  Some models require the `fast-mode-2026-02-01` beta header when `speed` is `"fast"`. See [fast mode](https://platform.claude.com/docs/en/build-with-claude/fast-mode?sdk=http) for which models.

  - `"standard"`

  - `"fast"`

- `system: optional string or array of BetaTextBlockParam`

  System prompt.

  A system prompt is a way of providing context and instructions to Claude, such as specifying a particular goal or role. See our [guide to system prompts](https://platform.claude.com/docs/en/build-with-claude/prompt-engineering/claude-prompting-best-practices?sdk=http#give-claude-a-role).

  - `string`

  - `array of BetaTextBlockParam`

    - `type: "text"`

    - `text: string`

      minLength: 1

    - `cache_control: optional BetaCacheControlEphemeral or null`

      Create a cache control breakpoint at this content block.

    - `citations: optional array of BetaTextCitationParam or null`

- `thinking: optional BetaThinkingConfigParam`

  Configuration for Claude's thinking.

  With `{"type": "adaptive"}`, Claude decides when and how much to think. With `{"type": "enabled"}` (manual extended thinking), you set a `budget_tokens` of at least 1,024. Thinking tokens count toward your `max_tokens` limit.

  Which `type` values are accepted, and what happens when you omit `thinking`, depend on the model. See [thinking](https://platform.claude.com/docs/en/build-with-claude/thinking?sdk=http#configuring-thinking) for each model's behavior.

  - `BetaThinkingConfigEnabled object`

    - `type: "enabled"`

    - `budget_tokens: number`

      Determines how many tokens Claude can use for its internal reasoning process. Larger budgets can enable more thorough analysis for complex problems, improving response quality.

      Must be ≥1024 and less than `max_tokens`.

      See [extended thinking](https://platform.claude.com/docs/en/build-with-claude/extended-thinking?sdk=http) for details.

      minimum: 1024

    - `block_binding: optional BetaThinkingBlockBinding or null`

      Controls for block binding: what happens when a thinking block this request sends back fails the conversation check. `null`, absent or an empty object means every default.

      - `prefix_mismatch_behavior: optional BetaThinkingPrefixMismatchBehavior or null`

        "error" (default) | "drop_block". What happens when a thinking block in `messages` fails the conversation check (it was created in a different conversation, or the messages before it have changed since). "error" fails the request with a 400 error. "drop_block" removes the failing blocks and the request proceeds; each removal is reported in `input_transformations`.

        - `"error"`

        - `"drop_block"`

    - `display: optional "summarized" or "omitted" or "updates" or "titles" or null`

      Controls how thinking content appears in the response. When set to `summarized`, thinking is returned normally. When set to `omitted`, thinking content is redacted but a signature is returned for multi-turn continuity. The default depends on the model; see [Controlling thinking display](https://platform.claude.com/docs/en/build-with-claude/thinking?sdk=http#controlling-thinking-display).

      - `"summarized"`

      - `"omitted"`

      - `"updates"`

      - `"titles"`

  - `BetaThinkingConfigDisabled object`

    - `type: "disabled"`

  - `BetaThinkingConfigBetweenTools object`

    - `type: "between_tools"`

  - `BetaThinkingConfigAdaptive object`

    - `type: "adaptive"`

    - `block_binding: optional BetaThinkingBlockBinding or null`

      Controls for block binding: what happens when a thinking block this request sends back fails the conversation check. `null`, absent or an empty object means every default.

    - `display: optional "summarized" or "omitted" or "updates" or "titles" or null`

      Controls how thinking content appears in the response. When set to `summarized`, thinking is returned normally. When set to `omitted`, thinking content is redacted but a signature is returned for multi-turn continuity. The default depends on the model; see [Controlling thinking display](https://platform.claude.com/docs/en/build-with-claude/thinking?sdk=http#controlling-thinking-display).

      - `"summarized"`

      - `"omitted"`

      - `"updates"`

      - `"titles"`

- `tool_choice: optional BetaToolChoice`

  How the model should use the provided tools. The model can use a specific tool, any available tool, decide by itself, or not use tools at all.

  - `BetaToolChoiceAuto object`

    The model will automatically decide whether to use tools.

    - `type: "auto"`

    - `disable_parallel_tool_use: optional boolean`

      Whether to disable parallel tool use.

      Defaults to `false`. If set to `true`, the model will output at most one tool use.

  - `BetaToolChoiceAny object`

    The model will use any available tools.

    - `type: "any"`

    - `disable_parallel_tool_use: optional boolean`

      Whether to disable parallel tool use.

      Defaults to `false`. If set to `true`, the model will output exactly one tool use.

  - `BetaToolChoiceTool object`

    The model will use the specified tool with `tool_choice.name`.

    - `type: "tool"`

    - `name: string`

      The name of the tool to use.

    - `disable_parallel_tool_use: optional boolean`

      Whether to disable parallel tool use.

      Defaults to `false`. If set to `true`, the model will output exactly one tool use.

  - `BetaToolChoiceNone object`

    The model will not be allowed to use tools.

    - `type: "none"`

- `tools: optional array of BetaTool or BetaToolBash20241022 or BetaToolBash20250124 or 26 more`

  Definitions of tools that the model may use.

  If you include `tools` in your API request, the model may return `tool_use` content blocks that represent the model's use of those tools. You can then run those tools using the tool input generated by the model and then optionally return results back to the model using `tool_result` content blocks.

  There are two types of tools: **client tools** and **server tools**. The behavior described below applies to client tools. For [server tools](https://platform.claude.com/docs/en/agents-and-tools/tool-use/server-tools?sdk=http), see their individual documentation as each has its own behavior (e.g., the [web search tool](https://platform.claude.com/docs/en/agents-and-tools/tool-use/web-search-tool?sdk=http)).

  Each tool definition includes:

  * `name`: Name of the tool.
  * `description`: Optional, but strongly-recommended description of the tool.
  * `input_schema`: [JSON schema](https://json-schema.org/draft/2020-12) for the tool `input` shape that the model will produce in `tool_use` output content blocks.

  For example, if you defined `tools` as:

  ```json
  [
    {
      "name": "get_stock_price",
      "description": "Get the current stock price for a given ticker symbol.",
      "input_schema": {
        "type": "object",
        "properties": {
          "ticker": {
            "type": "string",
            "description": "The stock ticker symbol, e.g. AAPL for Apple Inc."
          }
        },
        "required": ["ticker"]
      }
    }
  ]
  ```

  And then asked the model "What's the S&P 500 at today?", the model might produce `tool_use` content blocks in the response like this:

  ```json
  [
    {
      "type": "tool_use",
      "id": "toolu_01D7FLrfh4GYq7yT1ULFeyMV",
      "name": "get_stock_price",
      "input": { "ticker": "^GSPC" }
    }
  ]
  ```

  You might then run your `get_stock_price` tool with `{"ticker": "^GSPC"}` as an input, and return the following back to the model in a subsequent `user` message:

  ```json
  [
    {
      "type": "tool_result",
      "tool_use_id": "toolu_01D7FLrfh4GYq7yT1ULFeyMV",
      "content": "259.75 USD"
    }
  ]
  ```

  Tools can be used for workflows that include running client-side tools and functions, or more generally whenever you want the model to produce a particular JSON structure of output.

  See our [guide](https://platform.claude.com/docs/en/agents-and-tools/tool-use/overview?sdk=http) for more details.

  - `BetaTool object`

  - `BetaToolBash20241022 object`

  - `BetaToolBash20250124 object`

  - `BetaCodeExecutionTool20250522 object`

  - `BetaCodeExecutionTool20250825 object`

  - `BetaCodeExecutionTool20260120 object`

    A `tools` entry for the code execution tool, version `code_execution_20260120`. It adds REPL state persistence to version `code_execution_20250825`.

    REPL state persistence applies with programmatic tool calling. With it, the Python interpreter state, such as variable bindings, persists across requests that reuse the container.

    See the [code execution tool guide](https://platform.claude.com/docs/en/agents-and-tools/tool-use/code-execution-tool?sdk=http#tool-versions) to learn what each tool version adds.

  - `BetaCodeExecutionTool20260521 object`

    Code execution tool with REPL state persistence.

  - `BetaBrowserToolset20260801 object`

    The browser toolset: a single `tools[]` entry (carrying no
    `name`) that declares the browser tool family. The model is served
    the family's tool with any members disabled via `configs` removed
    from its schema.

  - `BetaToolComputerUse20241022 object`

  - `BetaMemoryTool20250818 object`

  - `BetaToolComputerUse20250124 object`

  - `BetaToolTextEditor20241022 object`

  - `BetaToolComputerUse20251124 object`

  - `BetaComputerToolset20260801 object`

    The computer toolset: a single `tools[]` entry (carrying no
    `name`) that declares the computer tool family. The model is
    served the family's tool with any members disabled via `configs`
    removed from its schema. Every member is enabled by default, zoom
    included. The single-tool options `display_number` and
    `enable_zoom` are not fields of a toolset entry — it carries only
    `type`, `configs`, and `cache_control`; zoom is controlled
    via `configs.zoom.enabled`.

  - `BetaToolTextEditor20250124 object`

  - `BetaToolTextEditor20250429 object`

  - `BetaToolTextEditor20250728 object`

  - `BetaWebSearchTool20250305 object`

  - `BetaWebFetchTool20250910 object`

  - `BetaWebSearchTool20260209 object`

  - `BetaWebFetchTool20260209 object`

  - `BetaWebFetchTool20260309 object`

    Web fetch tool with use_cache parameter for bypassing cached content.

  - `BetaWebSearchTool20260318 object`

  - `BetaWebFetchTool20260318 object`

  - `BetaAdvisorTool20260301 object`

  - `BetaToolSearchToolBM25_20251119 object`

  - `BetaToolSearchToolRegex20251119 object`

  - `BetaMCPToolset object`

    Configuration for a group of tools from an MCP server.

    Allows configuring enabled status and defer_loading for all tools
    from an MCP server, with optional per-tool overrides.

  - `BetaWaitTool20261101 object`

    The tool that the model calls when it has nothing to do until a running
    tool call has a result.

    Declare it from the first request of a conversation, so that `tools` does not
    change midway. A request must declare it once `messages` holds a `tool_result`
    whose `status` is `running`, or a later result for the same call.

    The API does not wait. After a `wait` call, send your next request when a
    result is ready, or when any `timeout_seconds` in the `wait` call's input or
    your `max_wait_seconds` has passed. In that request, answer the `wait` call
    with a `tool_result` of its own, and send each ready result as a `tool_result`
    with the `tool_use_id` of the call that it belongs to.

- `output_format: optional BetaJSONOutputFormat or null`

  **Deprecated**: Use `output_config.format` instead. This parameter will be removed in a future release.

  A schema to specify Claude's output format in responses. `output_config.format` replaces this parameter. See [structured outputs](https://platform.claude.com/docs/en/build-with-claude/structured-outputs?sdk=http)

### Returns

- `BetaMessageTokensCount object`

  - `context_management: BetaCountTokensContextManagementResponse or null`

    Information about context management applied to the message.

    - `original_input_tokens: number`

      The original token count before context management was applied

  - `input_tokens: number`

    The total number of tokens across the provided list of messages, system prompt, and tools.

### Errors

Any method can also return the general [HTTP errors](https://platform.claude.com/docs/en/api/errors?sdk=http).

Each code below is the value of `error.details.error_code` in the response body.

- `available_tools_limit_exceeded` (HTTP status 400)

  The tools available after a message exceed a limit on their number or their size.

- `claude_code_key_creator_not_member` (HTTP status 400)

  The API key belongs to the Claude Code workspace, and the user who created it is no longer a member of the organization or of that workspace.

- `compaction_block_ambiguous` (HTTP status 400)

  `messages` holds more than one `compaction` block with content. Send only the block the conversation returned last.

- `compaction_block_misplaced` (HTTP status 400)

  The `compaction` block is not the first block of the conversation, or is in a `system` message.

- `compaction_content_mismatch` (HTTP status 400)

  The `compaction` block's `content` differs from the text its `signature` recorded.

- `compaction_nothing_to_summarize` (HTTP status 400)

  `messages` holds no `user` or `assistant` content to summarize or adopt.

- `compaction_signature_invalid` (HTTP status 400)

  The `compaction` block's `signature` does not verify.

- `compaction_tool_changes_mismatch` (HTTP status 400)

  The `compaction` block's `tool_changes` differs from what was returned with the block.

- `document_text_limit_exceeded` (HTTP status 400)

  The request's PDFs hold too much text, or its cited documents and web search results could be split into too many sentences. Send less text.

- `mcp_server_name_invalid` (HTTP status 400)

  The model does not accept the name of an MCP server that the request names, in `mcp_servers` or in an `mcp_tool_use` block. Rename the server everywhere the request names it, then retry.

- `media_processing_failed` (HTTP status 400)

  The content of one or more images or documents in the request is corrupt, is not the kind of file that the block takes, or cannot be rendered. Replace or remove each block in `paths`, then retry. Token counting stops at the first PDF that fails, and then lists only that block.

- `organization_on_hold` (HTTP status 400)

  Anthropic has disabled the organization for trust and safety reasons. An organization disabled for any other reason, such as billing, does not get this code. `appeal_url`, when present, is where the organization can appeal.

- `organization_url_fetch_disabled` (HTTP status 400)

  Anthropic has turned off URL image and document sources, the `web_fetch` tool and `mcp_servers` for the organization, so the request cannot use them.

- `request_body_encoding_invalid` (HTTP status 400)

  The request body is not valid for its `Content-Encoding`.

- `request_body_encoding_unsupported` (HTTP status 400)

  The request's `Content-Encoding` is not supported.

- `request_json_values_limit_exceeded` (HTTP status 400)

  The request body holds more JSON values than the limit. Each string, number, boolean, null, array and object counts, at any depth; object keys do not. Send a request with fewer values.

- `resumption_request_changed` (HTTP status 400)

  The request differs from the paused request in a field that it must keep, or the blocks you appended are not the complete blocks returned before the pause. The message names the first field that differs. Send the same value, or the complete blocks.

- `resumption_token_invalid` (HTTP status 400)

  `resumption.token` is malformed or was not issued by Anthropic. Send the token from the paused response, unchanged.

- `resumption_token_required` (HTTP status 400)

  With `resumption` enabled, only a token can continue this response. Send the token from the paused response. If it has no token, start a new turn or disable `resumption`.

- `resumption_token_unusable` (HTTP status 400)

  The request could not continue from `resumption.token`. To start a new turn, remove the token and the blocks you appended, or on a Thread, create a new Thread.

- `tool_name_conflict` (HTTP status 400)

  A tool made available in `messages` takes a name that an available tool of another kind, or of another MCP server, already holds.

- `tool_reference_unresolved` (HTTP status 400)

  A tool change or MCP tool listing references a tool or MCP server that is not defined at that position in the conversation.

- `organization_mcp_servers_disabled` (HTTP status 403)

  An admin of the organization has turned off MCP servers in the Console, so the request cannot use `mcp_servers`.

- `organization_media_urls_disabled` (HTTP status 403)

  An admin of the organization has turned off URL sources in the Console, so the request cannot give an image or document by URL.

- `request_body_too_large_after_decoding` (HTTP status 413)

  The compressed request body exceeds the request size limit once decoded.

- `enforced_spend_limit_reached` (HTTP status 429)

  The organization has crossed the monthly API usage threshold of its API tier.

- `compaction_unavailable` (HTTP status 529)

  The compaction could not be completed for a transient server reason. Retry the request.

- `resumption_token_check_unavailable` (HTTP status 529)

  The server cannot check `resumption.token`, for a temporary reason. The token stays usable. Send the same request again.

### Example

```bash
curl https://api.anthropic.com/v1/messages/count_tokens \
    -H 'Content-Type: application/json' \
    -H 'anthropic-version: 2026-10-21' \
    -H "Authorization: Bearer $ANTHROPIC_API_KEY" \
    -d '{
          "messages": [
            {
              "content": "Hello, world",
              "role": "user"
            }
          ],
          "model": "claude-opus-5-5",
          "system": [
            {
              "text": "Today'\''s date is 2024-06-01.",
              "type": "text"
            }
          ],
          "thinking": {
            "type": "adaptive"
          },
          "tools": [
            {
              "input_schema": {
                "type": "object",
                "properties": {
                  "location": {
                    "description": "The city and state, e.g. San Francisco, CA",
                    "type": "string"
                  },
                  "unit": {
                    "description": "Unit for the output - one of (celsius, fahrenheit)",
                    "type": "string"
                  }
                },
                "required": [
                  "location"
                ]
              },
              "name": "name"
            }
          ]
        }'
```

#### Response (200)

```json
{
  "context_management": {
    "original_input_tokens": 0
  },
  "input_tokens": 2095
}
```

### Example (Amazon Bedrock)

```bash
curl https://bedrock-mantle.$AWS_REGION.api.aws/anthropic/v1/messages/count_tokens \
    -H 'Content-Type: application/json' \
    -H 'anthropic-version: 2026-10-21' \
    --aws-sigv4 "aws:amz:$AWS_REGION:bedrock-mantle" \
    --user "$AWS_ACCESS_KEY_ID:$AWS_SECRET_ACCESS_KEY" \
    -H "x-amz-security-token: $AWS_SESSION_TOKEN" \
    -d '{
          "messages": [
            {
              "content": "Hello, world",
              "role": "user"
            }
          ],
          "model": "anthropic.claude-opus-5-5",
          "system": [
            {
              "text": "Today'\''s date is 2024-06-01.",
              "type": "text"
            }
          ],
          "thinking": {
            "type": "adaptive"
          },
          "tools": [
            {
              "input_schema": {
                "type": "object",
                "properties": {
                  "location": {
                    "description": "The city and state, e.g. San Francisco, CA",
                    "type": "string"
                  },
                  "unit": {
                    "description": "Unit for the output - one of (celsius, fahrenheit)",
                    "type": "string"
                  }
                },
                "required": [
                  "location"
                ]
              },
              "name": "name"
            }
          ]
        }'
```

### Example (Claude Platform on AWS)

```bash
curl https://aws-external-anthropic.$AWS_REGION.api.aws/v1/messages/count_tokens \
    -H 'Content-Type: application/json' \
    -H 'anthropic-version: 2026-10-21' \
    --aws-sigv4 "aws:amz:$AWS_REGION:aws-external-anthropic" \
    --user "$AWS_ACCESS_KEY_ID:$AWS_SECRET_ACCESS_KEY" \
    -H "x-amz-security-token: $AWS_SESSION_TOKEN" \
    -H "anthropic-workspace-id: $ANTHROPIC_AWS_WORKSPACE_ID" \
    -d '{
          "messages": [
            {
              "content": "Hello, world",
              "role": "user"
            }
          ],
          "model": "claude-opus-5-5",
          "system": [
            {
              "text": "Today'\''s date is 2024-06-01.",
              "type": "text"
            }
          ],
          "thinking": {
            "type": "adaptive"
          },
          "tools": [
            {
              "input_schema": {
                "type": "object",
                "properties": {
                  "location": {
                    "description": "The city and state, e.g. San Francisco, CA",
                    "type": "string"
                  },
                  "unit": {
                    "description": "Unit for the output - one of (celsius, fahrenheit)",
                    "type": "string"
                  }
                },
                "required": [
                  "location"
                ]
              },
              "name": "name"
            }
          ]
        }'
```

### Example (Google Cloud, Anthropic managed)

```bash
curl https://claude.googleapis.com/v1/projects/$ANTHROPIC_GOOGLE_CLOUD_PROJECT/locations/global/workspaces/$ANTHROPIC_GOOGLE_CLOUD_WORKSPACE_ID/invoke/v1/messages/count_tokens \
    -H 'Content-Type: application/json' \
    -H 'anthropic-version: 2026-10-21' \
    -H "Authorization: Bearer $(gcloud auth application-default print-access-token)" \
    -d '{
          "messages": [
            {
              "content": "Hello, world",
              "role": "user"
            }
          ],
          "model": "claude-opus-5-5",
          "system": [
            {
              "text": "Today'\''s date is 2024-06-01.",
              "type": "text"
            }
          ],
          "thinking": {
            "type": "adaptive"
          },
          "tools": [
            {
              "input_schema": {
                "type": "object",
                "properties": {
                  "location": {
                    "description": "The city and state, e.g. San Francisco, CA",
                    "type": "string"
                  },
                  "unit": {
                    "description": "Unit for the output - one of (celsius, fahrenheit)",
                    "type": "string"
                  }
                },
                "required": [
                  "location"
                ]
              },
              "name": "name"
            }
          ]
        }'
```

### Example (Microsoft Foundry)

```bash
curl https://$ANTHROPIC_FOUNDRY_RESOURCE.services.ai.azure.com/anthropic/v1/messages/count_tokens \
    -H 'Content-Type: application/json' \
    -H 'anthropic-version: 2026-10-21' \
    -H "api-key: $ANTHROPIC_FOUNDRY_API_KEY" \
    -d '{
          "messages": [
            {
              "content": "Hello, world",
              "role": "user"
            }
          ],
          "model": "claude-opus-5-5",
          "system": [
            {
              "text": "Today'\''s date is 2024-06-01.",
              "type": "text"
            }
          ],
          "thinking": {
            "type": "adaptive"
          },
          "tools": [
            {
              "input_schema": {
                "type": "object",
                "properties": {
                  "location": {
                    "description": "The city and state, e.g. San Francisco, CA",
                    "type": "string"
                  },
                  "unit": {
                    "description": "Unit for the output - one of (celsius, fahrenheit)",
                    "type": "string"
                  }
                },
                "required": [
                  "location"
                ]
              },
              "name": "name"
            }
          ]
        }'
```

### Example (Google Cloud, Google managed)

```bash
curl https://aiplatform.googleapis.com/v1/projects/$ANTHROPIC_VERTEX_PROJECT_ID/locations/global/publishers/anthropic/models/count-tokens:rawPredict \
    -H 'Content-Type: application/json' \
    -H "Authorization: Bearer $(gcloud auth application-default print-access-token)" \
    -d '{
          "anthropic_version": "2026-10-21",
          "model": "claude-opus-5-5",
          "messages": [
            {
              "content": "Hello, world",
              "role": "user"
            }
          ],
          "system": [
            {
              "text": "Today'\''s date is 2024-06-01.",
              "type": "text"
            }
          ],
          "thinking": {
            "type": "adaptive"
          },
          "tools": [
            {
              "input_schema": {
                "type": "object",
                "properties": {
                  "location": {
                    "description": "The city and state, e.g. San Francisco, CA",
                    "type": "string"
                  },
                  "unit": {
                    "description": "Unit for the output - one of (celsius, fahrenheit)",
                    "type": "string"
                  }
                },
                "required": [
                  "location"
                ]
              },
              "name": "name"
            }
          ]
        }'
```

## Domain types

### Beta Advisor Message Iteration Usage

- `BetaAdvisorMessageIterationUsage object`

  Token usage for an advisor sub-inference iteration.

  - `type: "advisor_message"`

    Usage for an advisor sub-inference iteration

    default: advisor_message

  - `cache_creation: BetaCacheCreation or null`

    Breakdown of cached tokens by TTL

    - `ephemeral_1h_input_tokens: number`

      The number of input tokens used to create the 1 hour cache entry.

      default: 0, minimum: 0

    - `ephemeral_5m_input_tokens: number`

      The number of input tokens used to create the 5 minute cache entry.

      default: 0, minimum: 0

  - `cache_creation_input_tokens: number`

    The number of input tokens used to create the cache entry.

    default: 0, minimum: 0

  - `cache_read_input_tokens: number`

    The number of input tokens read from the cache.

    default: 0, minimum: 0

  - `input_tokens: number`

    The number of input tokens which were used.

    minimum: 0

  - `model: Model`

    The model that will complete your prompt.

    See [models](https://docs.anthropic.com/en/docs/models-overview) for additional details and options.

    - `"claude-opus-5-6"`

      Powerful intelligence for coding, knowledge work, and long-running agents

    - `"claude-sonnet-5-6"`

      Efficient model for coding and agents

    - `"claude-fable-5-2"`

      Built for the most ambitious work in coding, enterprise workflows, and the sciences

    - `"claude-mythos-5-2"`

      Built for the most demanding cybersecurity and life sciences research, available through verification programs

    - `"claude-haiku-5-5"`

      Fastest model for high-volume, real-time tasks

    - `"claude-sonnet-5-5"`

      Efficient model for coding and agents

    - `"claude-fable-5-1"`

      Frontier intelligence for ambitious tasks across coding, scientific discovery, and enterprise workflows

    - `"claude-opus-5-5"`

      Powerful intelligence for coding, knowledge work, and long-running agents

    - `"claude-mythos-5-1"`

      Our most capable model for cybersecurity and biology research, available through trusted access programs

    - `"claude-sonnet-5"`

      Efficient model for coding and agents

    - `"claude-fable-5"`

      Next generation of intelligence for the hardest knowledge work and coding problems

    - `"claude-mythos-5"`

      Most capable model for cybersecurity and biology research

    - `"claude-opus-5"`

      Powerful intelligence for long-running agents and coding

    - `"claude-opus-4-8"`

      Powerful intelligence for long-running agents and coding

    - `"claude-opus-4-7"`

      Powerful intelligence for long-running agents and coding

    - `"claude-opus-4-6"`

      Powerful intelligence for long-running agents and coding

    - `"claude-sonnet-4-6"`

      Best combination of speed and intelligence

    - `"claude-haiku-4-5"`

    - `"claude-haiku-4-5-20251001"`

    - `"claude-opus-4-5"`

      **Deprecated**: Will reach end-of-life on January 22, 2027. Please migrate to claude-opus-5-5. Visit https://docs.anthropic.com/en/docs/resources/model-deprecations for more information.

      Powerful intelligence for long-running agents and coding

    - `"claude-opus-4-5-20251101"`

      **Deprecated**: Will reach end-of-life on January 22, 2027. Please migrate to claude-opus-5-5. Visit https://docs.anthropic.com/en/docs/resources/model-deprecations for more information.

      Powerful intelligence for long-running agents and coding

    - `string`

  - `output_tokens: number`

    The number of output tokens which were used.

    minimum: 0

### Beta Advisor Redacted Result Block

- `BetaAdvisorRedactedResultBlock object`

  - `type: "advisor_redacted_result"`

    default: advisor_redacted_result

  - `encrypted_content: string`

    Opaque blob containing the advisor's output. Round-trip verbatim; do not inspect or modify.

  - `stop_reason: string or null`

    The advisor sub-inference's stop reason (same values as the top-level message `stop_reason`).

### Beta Advisor Redacted Result Block Param

- `BetaAdvisorRedactedResultBlockParam object`

  - `type: "advisor_redacted_result"`

  - `encrypted_content: string`

    Opaque blob produced by a prior response; must be round-tripped verbatim.

  - `stop_reason: optional string or null`

### Beta Advisor Result Block

- `BetaAdvisorResultBlock object`

  - `type: "advisor_result"`

    default: advisor_result

  - `stop_reason: string or null`

    The advisor sub-inference's stop reason (same values as the top-level message `stop_reason`). `max_tokens` indicates the advisor's output was truncated at the tool's `max_tokens` value or the advisor model's policy cap.

  - `text: string`

### Beta Advisor Result Block Param

- `BetaAdvisorResultBlockParam object`

  - `type: "advisor_result"`

  - `text: string`

  - `stop_reason: optional string or null`

### Beta Advisor Tool 20260301

- `BetaAdvisorTool20260301 object`

  - `type: "advisor_20260301"`

  - `model: Model`

    The model that will complete your prompt.

    See [models](https://docs.anthropic.com/en/docs/models-overview) for additional details and options.

    - `"claude-opus-5-6"`

      Powerful intelligence for coding, knowledge work, and long-running agents

    - `"claude-sonnet-5-6"`

      Efficient model for coding and agents

    - `"claude-fable-5-2"`

      Built for the most ambitious work in coding, enterprise workflows, and the sciences

    - `"claude-mythos-5-2"`

      Built for the most demanding cybersecurity and life sciences research, available through verification programs

    - `"claude-haiku-5-5"`

      Fastest model for high-volume, real-time tasks

    - `"claude-sonnet-5-5"`

      Efficient model for coding and agents

    - `"claude-fable-5-1"`

      Frontier intelligence for ambitious tasks across coding, scientific discovery, and enterprise workflows

    - `"claude-opus-5-5"`

      Powerful intelligence for coding, knowledge work, and long-running agents

    - `"claude-mythos-5-1"`

      Our most capable model for cybersecurity and biology research, available through trusted access programs

    - `"claude-sonnet-5"`

      Efficient model for coding and agents

    - `"claude-fable-5"`

      Next generation of intelligence for the hardest knowledge work and coding problems

    - `"claude-mythos-5"`

      Most capable model for cybersecurity and biology research

    - `"claude-opus-5"`

      Powerful intelligence for long-running agents and coding

    - `"claude-opus-4-8"`

      Powerful intelligence for long-running agents and coding

    - `"claude-opus-4-7"`

      Powerful intelligence for long-running agents and coding

    - `"claude-opus-4-6"`

      Powerful intelligence for long-running agents and coding

    - `"claude-sonnet-4-6"`

      Best combination of speed and intelligence

    - `"claude-haiku-4-5"`

    - `"claude-haiku-4-5-20251001"`

    - `"claude-opus-4-5"`

      **Deprecated**: Will reach end-of-life on January 22, 2027. Please migrate to claude-opus-5-5. Visit https://docs.anthropic.com/en/docs/resources/model-deprecations for more information.

      Powerful intelligence for long-running agents and coding

    - `"claude-opus-4-5-20251101"`

      **Deprecated**: Will reach end-of-life on January 22, 2027. Please migrate to claude-opus-5-5. Visit https://docs.anthropic.com/en/docs/resources/model-deprecations for more information.

      Powerful intelligence for long-running agents and coding

    - `string`

  - `name: "advisor"`

    Name of the tool.

    This is how the tool will be called by the model and in `tool_use` blocks.

  - `allowed_callers: optional array of "direct" or "code_execution_20250825" or "code_execution_20260120" or "code_execution_20260521"`

    - `"direct"`

    - `"code_execution_20250825"`

    - `"code_execution_20260120"`

    - `"code_execution_20260521"`

  - `cache_control: optional BetaCacheControlEphemeral or null`

    Create a cache control breakpoint at this content block.

    - `type: "ephemeral"`

    - `ttl: optional "5m" or "1h"`

      The time-to-live for the cache control breakpoint.

      This may be one the following values:

      - `5m`: 5 minutes
      - `1h`: 1 hour

      Defaults to `5m`. See [prompt caching pricing](https://platform.claude.com/docs/en/build-with-claude/prompt-caching?sdk=http) for details.

      - `"5m"`

      - `"1h"`

  - `caching: optional BetaCacheControlEphemeral or null`

    Caching for the advisor's own prompt. When set, each advisor call writes a cache entry at the given TTL so subsequent calls in the same conversation read the stable prefix. When omitted, the advisor prompt is not cached.

  - `defer_loading: optional boolean`

    If true, tool will not be included in initial system prompt. Only loaded when returned via tool_reference from tool search.

  - `max_tokens: optional number or null`

    Bounds the advisor's total output (thinking + text) per call. When the advisor hits this cap, the returned advisor_result or advisor_redacted_result block carries stop_reason='max_tokens', and a truncation note is appended to the advice text the worker model sees (inside the encrypted blob in redacted mode). When set, the API also passes the advisor its remaining-token budget, so the advisor shapes its output toward the cap. When omitted, the advisor model's default output cap applies and the API doesn't pass a budget.

    minimum: 1024

  - `max_uses: optional number or null`

    Maximum number of times the tool can be used in the API request.

    minimum: 1

  - `strict: optional boolean`

    When true, guarantees schema validation on tool names and inputs

### Beta Advisor Tool Result Block

- `BetaAdvisorToolResultBlock object`

  - `type: "advisor_tool_result"`

    default: advisor_tool_result

  - `content: BetaAdvisorToolResultErrorObject or BetaAdvisorResultBlock or BetaAdvisorRedactedResultBlock`

    - `BetaAdvisorToolResultErrorObject object`

      - `type: "advisor_tool_result_error"`

        default: advisor_tool_result_error

      - `error_code: "max_uses_exceeded" or "prompt_too_long" or "too_many_requests" or 4 more`

        - `"max_uses_exceeded"`

        - `"prompt_too_long"`

        - `"too_many_requests"`

        - `"overloaded"`

        - `"unavailable"`

        - `"execution_time_exceeded"`

        - `"model_not_found"`

    - `BetaAdvisorResultBlock object`

      - `type: "advisor_result"`

        default: advisor_result

      - `stop_reason: string or null`

        The advisor sub-inference's stop reason (same values as the top-level message `stop_reason`). `max_tokens` indicates the advisor's output was truncated at the tool's `max_tokens` value or the advisor model's policy cap.

      - `text: string`

    - `BetaAdvisorRedactedResultBlock object`

      - `type: "advisor_redacted_result"`

        default: advisor_redacted_result

      - `encrypted_content: string`

        Opaque blob containing the advisor's output. Round-trip verbatim; do not inspect or modify.

      - `stop_reason: string or null`

        The advisor sub-inference's stop reason (same values as the top-level message `stop_reason`).

  - `tool_use_id: string`

    pattern: ^srvtoolu_[a-zA-Z0-9_]+$

### Beta Advisor Tool Result Block Param

- `BetaAdvisorToolResultBlockParam object`

  - `type: "advisor_tool_result"`

  - `content: BetaAdvisorToolResultErrorParam or BetaAdvisorResultBlockParam or BetaAdvisorRedactedResultBlockParam`

    - `BetaAdvisorToolResultErrorParam object`

      - `type: "advisor_tool_result_error"`

      - `error_code: "max_uses_exceeded" or "prompt_too_long" or "too_many_requests" or 4 more`

        - `"max_uses_exceeded"`

        - `"prompt_too_long"`

        - `"too_many_requests"`

        - `"overloaded"`

        - `"unavailable"`

        - `"execution_time_exceeded"`

        - `"model_not_found"`

    - `BetaAdvisorResultBlockParam object`

      - `type: "advisor_result"`

      - `text: string`

      - `stop_reason: optional string or null`

    - `BetaAdvisorRedactedResultBlockParam object`

      - `type: "advisor_redacted_result"`

      - `encrypted_content: string`

        Opaque blob produced by a prior response; must be round-tripped verbatim.

      - `stop_reason: optional string or null`

  - `tool_use_id: string`

    pattern: ^srvtoolu_[a-zA-Z0-9_]+$

  - `cache_control: optional BetaCacheControlEphemeral or null`

    Create a cache control breakpoint at this content block.

    - `type: "ephemeral"`

    - `ttl: optional "5m" or "1h"`

      The time-to-live for the cache control breakpoint.

      This may be one the following values:

      - `5m`: 5 minutes
      - `1h`: 1 hour

      Defaults to `5m`. See [prompt caching pricing](https://platform.claude.com/docs/en/build-with-claude/prompt-caching?sdk=http) for details.

      - `"5m"`

      - `"1h"`

### Beta Advisor Tool Result Error Object

- `BetaAdvisorToolResultErrorObject object`

  - `type: "advisor_tool_result_error"`

    default: advisor_tool_result_error

  - `error_code: "max_uses_exceeded" or "prompt_too_long" or "too_many_requests" or 4 more`

    - `"max_uses_exceeded"`

    - `"prompt_too_long"`

    - `"too_many_requests"`

    - `"overloaded"`

    - `"unavailable"`

    - `"execution_time_exceeded"`

    - `"model_not_found"`

### Beta Advisor Tool Result Error Param

- `BetaAdvisorToolResultErrorParam object`

  - `type: "advisor_tool_result_error"`

  - `error_code: "max_uses_exceeded" or "prompt_too_long" or "too_many_requests" or 4 more`

    - `"max_uses_exceeded"`

    - `"prompt_too_long"`

    - `"too_many_requests"`

    - `"overloaded"`

    - `"unavailable"`

    - `"execution_time_exceeded"`

    - `"model_not_found"`

### Beta All Thinking Turns

- `BetaAllThinkingTurns object`

  - `type: "all"`

### Beta Assistant Message Param

- `BetaAssistantMessageParam object`

  - `content: BetaMessageContentParam`

    - `string`

    - `array of BetaContentBlockParam`

      - `BetaTextBlockParam object`

        - `type: "text"`

        - `text: string`

          minLength: 1

        - `cache_control: optional BetaCacheControlEphemeral or null`

          Create a cache control breakpoint at this content block.

          - `type: "ephemeral"`

          - `ttl: optional "5m" or "1h"`

            The time-to-live for the cache control breakpoint.

            This may be one the following values:

            - `5m`: 5 minutes
            - `1h`: 1 hour

            Defaults to `5m`. See [prompt caching pricing](https://platform.claude.com/docs/en/build-with-claude/prompt-caching?sdk=http) for details.

            - `"5m"`

            - `"1h"`

        - `citations: optional array of BetaTextCitationParam or null`

          - `BetaCitationCharLocationParam object`

            - `type: "char_location"`

            - `cited_text: string`

            - `document_index: number`

              minimum: 0

            - `document_title: string or null`

              minLength: 1, maxLength: 500

            - `end_char_index: number`

            - `start_char_index: number`

              minimum: 0

          - `BetaCitationPageLocationParam object`

            - `type: "page_location"`

            - `cited_text: string`

            - `document_index: number`

              minimum: 0

            - `document_title: string or null`

              minLength: 1, maxLength: 500

            - `end_page_number: number`

            - `start_page_number: number`

              minimum: 1

          - `BetaCitationContentBlockLocationParam object`

            - `type: "content_block_location"`

            - `cited_text: string`

              The full text of the cited block range, concatenated.

              Always equals the contents of `content[start_block_index:end_block_index]` joined together. The text block is the minimal citable unit; this field is never a substring of a single block. Not counted toward output tokens, and not counted toward input tokens when sent back in subsequent turns.

            - `document_index: number`

              minimum: 0

            - `document_title: string or null`

              minLength: 1, maxLength: 500

            - `end_block_index: number`

              Exclusive 0-based end index of the cited block range in the source's `content` array.

              Always greater than `start_block_index`; a single-block citation has `end_block_index = start_block_index + 1`.

            - `start_block_index: number`

              0-based index of the first cited block in the source's `content` array.

              minimum: 0

          - `BetaCitationWebSearchResultLocationParam object`

            - `type: "web_search_result_location"`

            - `cited_text: string`

            - `encrypted_index: string`

            - `title: string or null`

              minLength: 1, maxLength: 512

            - `url: string`

              minLength: 1

          - `BetaCitationSearchResultLocationParam object`

            - `type: "search_result_location"`

            - `cited_text: string`

              The full text of the cited block range, concatenated.

              Always equals the contents of `content[start_block_index:end_block_index]` joined together. The text block is the minimal citable unit; this field is never a substring of a single block. Not counted toward output tokens, and not counted toward input tokens when sent back in subsequent turns.

            - `end_block_index: number`

              Exclusive 0-based end index of the cited block range in the source's `content` array.

              Always greater than `start_block_index`; a single-block citation has `end_block_index = start_block_index + 1`.

            - `search_result_index: number`

              0-based index of the cited search result among all `search_result` content blocks in the request, in the order they appear across messages and tool results.

              Counted separately from `document_index`; server-side web search results are not included in this count.

              minimum: 0

            - `source: string`

            - `start_block_index: number`

              0-based index of the first cited block in the source's `content` array.

              minimum: 0

            - `title: string or null`

      - `BetaImageBlockParam object`

        - `type: "image"`

        - `source: BetaBase64ImageSource or BetaURLImageSource or BetaFileImageSource`

          - `BetaBase64ImageSource object`

            - `type: "base64"`

            - `data: string`

              format: byte

            - `media_type: "image/jpeg" or "image/png" or "image/gif" or "image/webp"`

              - `"image/jpeg"`

              - `"image/png"`

              - `"image/gif"`

              - `"image/webp"`

          - `BetaURLImageSource object`

            - `type: "url"`

            - `url: string`

          - `BetaFileImageSource object`

            - `type: "file"`

            - `file_id: string`

        - `cache_control: optional BetaCacheControlEphemeral or null`

          Create a cache control breakpoint at this content block.

        - `transformations: optional BetaImageTransformationsParam or null`

          Configures the transformations the server applies to this image before the model observes it. Each key names a condition the server transforms images for; its value selects the transformation applied. Omitted keys keep their default behavior, and an empty object is equivalent to omitting the field.

          - `oversized_image: optional "downsize" or "error"`

            What the server does when this image exceeds the model's maximum image size. `"downsize"` (the default) scales the image down to fit, which changes the dimensions the model observes without telling you. `"error"` instead rejects the request with a 400 error naming the image's dimensions and the largest dimensions that fit, so you can scale the image deliberately — your image is never silently scaled down.

            - `"downsize"`

            - `"error"`

      - `BetaRequestDocumentBlock object`

        - `type: "document"`

        - `source: BetaBase64PDFSource or BetaPlainTextSource or BetaContentBlockSource or 2 more`

          - `BetaBase64PDFSource object`

            - `type: "base64"`

            - `data: string`

              format: byte

            - `media_type: "application/pdf"`

          - `BetaPlainTextSource object`

            - `type: "text"`

            - `data: string`

            - `media_type: "text/plain"`

          - `BetaContentBlockSource object`

            - `type: "content"`

            - `content: string or array of BetaContentBlockSourceContent`

              - `string`

              - `BetaContentBlockSourceContent = array of BetaContentBlockSourceContent`

                - `BetaTextBlockParam object`

                - `BetaImageBlockParam object`

          - `BetaURLPDFSource object`

            - `type: "url"`

            - `url: string`

          - `BetaFileDocumentSource object`

            - `type: "file"`

            - `file_id: string`

        - `cache_control: optional BetaCacheControlEphemeral or null`

          Create a cache control breakpoint at this content block.

        - `citations: optional BetaCitationsConfigParam or null`

          - `enabled: optional boolean`

        - `context: optional string or null`

          minLength: 1

        - `title: optional string or null`

          minLength: 1, maxLength: 500

      - `BetaSearchResultBlockParam object`

        - `type: "search_result"`

        - `content: array of BetaTextBlockParam`

          - `type: "text"`

          - `text: string`

            minLength: 1

          - `cache_control: optional BetaCacheControlEphemeral or null`

            Create a cache control breakpoint at this content block.

          - `citations: optional array of BetaTextCitationParam or null`

        - `source: string`

        - `title: string`

        - `cache_control: optional BetaCacheControlEphemeral or null`

          Create a cache control breakpoint at this content block.

        - `citations: optional BetaCitationsConfigParam`

      - `BetaThinkingBlockParam object`

        - `type: "thinking"`

        - `signature: string`

          The `signature` value of this thinking block, exactly as returned by the API in a previous response. Used to verify that the block was generated by Claude.

          Thinking blocks must be passed back unmodified and in their original order; a modified block results in a 400 `invalid_request_error`.

        - `thinking: string`

          The `thinking` text of this block as returned by the API.

      - `BetaRedactedThinkingBlockParam object`

        - `type: "redacted_thinking"`

        - `data: string`

          The `data` value of this redacted thinking block, exactly as returned by the API in a previous response. Opaque and encrypted; pass it back unchanged.

      - `BetaToolUseBlockParam object`

        - `type: "tool_use"`

        - `id: string`

          pattern: ^[a-zA-Z0-9_-]+$

        - `input: map[unknown]`

        - `name: string`

          minLength: 1, maxLength: 200

        - `cache_control: optional BetaCacheControlEphemeral or null`

          Create a cache control breakpoint at this content block.

        - `caller: optional BetaDirectCaller or BetaServerToolCaller or BetaServerToolCaller20260120`

          - `BetaDirectCaller object`

            Tool invocation directly from the model.

            - `type: "direct"`

          - `BetaServerToolCaller object`

            Tool invocation generated by a server-side tool.

            - `type: "code_execution_20250825"`

            - `tool_id: string`

              pattern: ^srvtoolu_[a-zA-Z0-9_]+$

          - `BetaServerToolCaller20260120 object`

            - `type: "code_execution_20260120"`

            - `tool_id: string`

              pattern: ^srvtoolu_[a-zA-Z0-9_]+$

        - `toolset_name: optional string or null`

          For a toolset member tool_use, the toolset family this member belongs to.

          minLength: 1, maxLength: 64, pattern: ^[a-zA-Z0-9_-]+$

      - `BetaToolResultBlockParam object`

        - `type: "tool_result"`

        - `tool_use_id: string`

          pattern: ^[a-zA-Z0-9_-]+$

        - `cache_control: optional BetaCacheControlEphemeral or null`

          Create a cache control breakpoint at this content block.

        - `content: optional string or array of BetaTextBlockParam or BetaImageBlockParam or BetaSearchResultBlockParam or 3 more`

          - `string`

          - `array of BetaTextBlockParam or BetaImageBlockParam or BetaSearchResultBlockParam or 3 more`

            - `BetaTextBlockParam object`

            - `BetaImageBlockParam object`

            - `BetaSearchResultBlockParam object`

            - `BetaRequestDocumentBlock object`

            - `BetaToolReferenceBlockParam object`

              Tool reference block that can be included in tool_result content.

              - `type: "tool_reference"`

              - `tool_name: string`

                minLength: 1, maxLength: 256, pattern: ^[a-zA-Z0-9_-]{1,256}$

              - `cache_control: optional BetaCacheControlEphemeral or null`

                Create a cache control breakpoint at this content block.

            - `BetaBrowserStateBlockParam object`

              The caller's browser state after a browser toolset member call —
              the full inventory of open tabs, which tab is active, and any side
              effects (tabs opened, download state changes) the call produced.

              At most one per `tool_result`, only on a non-error result answering a
              browser toolset member `tool_use`. The server renders the
              model-visible text from it; the model never sees the raw fields.

              - `type: "browser_state"`

              - `tabs: array of BetaBrowserStateTabEntry`

                All tabs open in the browser after this call — the full inventory, not a delta. May be empty. Whenever non-empty, exactly one entry carries `active: true`.

                maxItems: 100

                - `tab_id: string`

                  The caller-assigned identifier for this tab, unique within the inventory.

                  minLength: 1, maxLength: 4096, pattern: ^[^\x00-\x1f\x7f-\x9f\u2028\u2029]*$

                - `title: string`

                  The title of the page the tab is showing. May be empty.

                  maxLength: 4096, pattern: ^[^\x00-\x1f\x7f-\x9f\u2028\u2029]*$

                - `url: string`

                  The URL of the page the tab is showing. May be empty.

                  maxLength: 4096, pattern: ^[^\x00-\x1f\x7f-\x9f\u2028\u2029]*$

                - `active: optional boolean`

                  Whether this tab is the active tab after this call. Whenever `tabs` is non-empty, exactly one entry is marked `active: true`.

              - `cache_control: optional BetaCacheControlEphemeral or null`

                Create a cache control breakpoint at this content block.

              - `state_changes: optional array of BetaBrowserStateChange or null`

                Tabs opened and download state changes during this call. "Nothing to report" is expressed by omitting the field, never by an empty list.

                minItems: 1, maxItems: 200

                - `BetaBrowserStateChangeTabOpened object`

                  A tab this call's execution opened that remains open at its end —
                  the creation delta of the `tabs` inventory, not an event log.

                  Carries only the `tab_id`; the tab's `title` and `url` live on its
                  `tabs` entry, which must include the same `tab_id`. A tab opened
                  during a failed call gets no deferred `tab_opened`; it simply appears
                  in the next result's `tabs` inventory.

                  - `type: "tab_opened"`

                  - `tab_id: string`

                    The `tab_id` of the opened tab, present in `tabs`.

                    minLength: 1, maxLength: 4096, pattern: ^[^\x00-\x1f\x7f-\x9f\u2028\u2029]*$

                - `BetaBrowserStateChangeDownloadStarted object`

                  A file download that started during this call.

                  - `type: "download_started"`

                  - `download_id: string`

                    The caller-assigned identifier for this download, stable across the state changes reporting it.

                    minLength: 1, maxLength: 4096, pattern: ^[^\x00-\x1f\x7f-\x9f\u2028\u2029]*$

                  - `url: string`

                    The final post-redirect URL the download was served from.

                    maxLength: 4096, pattern: ^[^\x00-\x1f\x7f-\x9f\u2028\u2029]*$

                - `BetaBrowserStateChangeDownloadCompleted object`

                  A file download that finished during this call, reported with the
                  same `download_id` as its `download_started` — or without a prior
                  `download_started`, when the download finished during the call that
                  started it (at most one state change per `download_id` per result).

                  - `type: "download_completed"`

                  - `download_id: string`

                    The caller-assigned identifier for this download, stable across the state changes reporting it.

                    minLength: 1, maxLength: 4096, pattern: ^[^\x00-\x1f\x7f-\x9f\u2028\u2029]*$

                  - `url: string`

                    The final post-redirect URL the download was served from.

                    maxLength: 4096, pattern: ^[^\x00-\x1f\x7f-\x9f\u2028\u2029]*$

                  - `path: optional string or null`

                    Where the executor saved the file, on the executor's filesystem. Only included when another tool in the same environment can read the file at that path.

                    maxLength: 4096, pattern: ^[^\x00-\x1f\x7f-\x9f\u2028\u2029]*$

                  - `size_bytes: optional number or null`

                    The completed download's size.

                    minimum: 0

                - `BetaBrowserStateChangeDownloadFailed object`

                  A file download that failed — or was cancelled — during this call.

                  - `type: "download_failed"`

                  - `download_id: string`

                    The caller-assigned identifier for this download, stable across the state changes reporting it.

                    minLength: 1, maxLength: 4096, pattern: ^[^\x00-\x1f\x7f-\x9f\u2028\u2029]*$

                  - `url: string`

                    The final post-redirect URL the download was served from.

                    maxLength: 4096, pattern: ^[^\x00-\x1f\x7f-\x9f\u2028\u2029]*$

                  - `error: optional string or null`

                    The failure or cancellation detail, when known.

                    maxLength: 4096, pattern: ^[^\x00-\x1f\x7f-\x9f\u2028\u2029]*$

        - `is_error: optional boolean`

        - `status: optional "running" or "completed" or "failed"`

          The state of the tool call after this result. `running` keeps the call open, so that later `user` messages can send more results for it. `running` works only for a call to a custom tool that the request defines, and only when the model made that call directly, not from code execution. The request must then declare the `wait_20261101` tool. `completed` and `failed` end the call, and `failed` means the same as `is_error: true`. `status` and `is_error` cannot be sent together. Without `status`, the call ends as `failed` if `is_error` is true, and as `completed` otherwise.

          - `"running"`

          - `"completed"`

          - `"failed"`

        - `toolset_name: optional string or null`

          For a toolset member tool_result, the toolset family of the paired tool_use.

          minLength: 1, maxLength: 64, pattern: ^[a-zA-Z0-9_-]+$

      - `BetaServerToolUseBlockParam object`

        - `type: "server_tool_use"`

        - `id: string`

          pattern: ^srvtoolu_[a-zA-Z0-9_]+$

        - `input: map[unknown]`

        - `name: "advisor" or "web_search" or "web_fetch" or 5 more`

          - `"advisor"`

          - `"web_search"`

          - `"web_fetch"`

          - `"code_execution"`

          - `"bash_code_execution"`

          - `"text_editor_code_execution"`

          - `"tool_search_tool_regex"`

          - `"tool_search_tool_bm25"`

        - `cache_control: optional BetaCacheControlEphemeral or null`

          Create a cache control breakpoint at this content block.

        - `caller: optional BetaDirectCaller or BetaServerToolCaller or BetaServerToolCaller20260120`

          - `BetaDirectCaller object`

            Tool invocation directly from the model.

          - `BetaServerToolCaller object`

            Tool invocation generated by a server-side tool.

          - `BetaServerToolCaller20260120 object`

      - `BetaWebSearchToolResultBlockParam object`

        - `type: "web_search_tool_result"`

        - `content: BetaWebSearchToolResultBlockParamContent`

          - `ResultBlock = array of BetaWebSearchResultBlockParam`

            - `type: "web_search_result"`

            - `encrypted_content: string`

            - `title: string`

            - `url: string`

            - `page_age: optional string or null`

          - `BetaWebSearchToolRequestErrorObject object`

            - `type: "web_search_tool_result_error"`

            - `error_code: BetaWebSearchToolResultErrorCode`

              - `"invalid_tool_input"`

              - `"unavailable"`

              - `"max_uses_exceeded"`

              - `"too_many_requests"`

              - `"query_too_long"`

              - `"request_too_large"`

        - `tool_use_id: string`

          pattern: ^srvtoolu_[a-zA-Z0-9_]+$

        - `cache_control: optional BetaCacheControlEphemeral or null`

          Create a cache control breakpoint at this content block.

        - `caller: optional BetaDirectCaller or BetaServerToolCaller or BetaServerToolCaller20260120`

          - `BetaDirectCaller object`

            Tool invocation directly from the model.

          - `BetaServerToolCaller object`

            Tool invocation generated by a server-side tool.

          - `BetaServerToolCaller20260120 object`

      - `BetaWebFetchToolResultBlockParam object`

        - `type: "web_fetch_tool_result"`

        - `content: BetaWebFetchToolResultErrorBlockParam or BetaWebFetchBlockParam`

          - `BetaWebFetchToolResultErrorBlockParam object`

            - `type: "web_fetch_tool_result_error"`

            - `error_code: BetaWebFetchToolResultErrorCode`

              - `"invalid_tool_input"`

              - `"url_too_long"`

              - `"url_not_allowed"`

              - `"url_not_in_prior_context"`

              - `"url_not_accessible"`

              - `"unsupported_content_type"`

              - `"too_many_requests"`

              - `"max_uses_exceeded"`

              - `"unavailable"`

              - `"content_too_large"`

          - `BetaWebFetchBlockParam object`

            - `type: "web_fetch_result"`

            - `content: BetaRequestDocumentBlock`

            - `url: string`

              Fetched content URL

            - `retrieved_at: optional string or null`

              ISO 8601 timestamp when the content was retrieved

        - `tool_use_id: string`

          pattern: ^srvtoolu_[a-zA-Z0-9_]+$

        - `cache_control: optional BetaCacheControlEphemeral or null`

          Create a cache control breakpoint at this content block.

        - `caller: optional BetaDirectCaller or BetaServerToolCaller or BetaServerToolCaller20260120`

          - `BetaDirectCaller object`

            Tool invocation directly from the model.

          - `BetaServerToolCaller object`

            Tool invocation generated by a server-side tool.

          - `BetaServerToolCaller20260120 object`

      - `BetaAdvisorToolResultBlockParam object`

        - `type: "advisor_tool_result"`

        - `content: BetaAdvisorToolResultErrorParam or BetaAdvisorResultBlockParam or BetaAdvisorRedactedResultBlockParam`

          - `BetaAdvisorToolResultErrorParam object`

            - `type: "advisor_tool_result_error"`

            - `error_code: "max_uses_exceeded" or "prompt_too_long" or "too_many_requests" or 4 more`

              - `"max_uses_exceeded"`

              - `"prompt_too_long"`

              - `"too_many_requests"`

              - `"overloaded"`

              - `"unavailable"`

              - `"execution_time_exceeded"`

              - `"model_not_found"`

          - `BetaAdvisorResultBlockParam object`

            - `type: "advisor_result"`

            - `text: string`

            - `stop_reason: optional string or null`

          - `BetaAdvisorRedactedResultBlockParam object`

            - `type: "advisor_redacted_result"`

            - `encrypted_content: string`

              Opaque blob produced by a prior response; must be round-tripped verbatim.

            - `stop_reason: optional string or null`

        - `tool_use_id: string`

          pattern: ^srvtoolu_[a-zA-Z0-9_]+$

        - `cache_control: optional BetaCacheControlEphemeral or null`

          Create a cache control breakpoint at this content block.

      - `BetaCodeExecutionToolResultBlockParam object`

        - `type: "code_execution_tool_result"`

        - `content: BetaCodeExecutionToolResultBlockParamContent`

          - `BetaCodeExecutionToolResultErrorParam object`

            - `type: "code_execution_tool_result_error"`

            - `error_code: BetaCodeExecutionToolResultErrorCode`

              - `"invalid_tool_input"`

              - `"unavailable"`

              - `"too_many_requests"`

              - `"execution_time_exceeded"`

          - `BetaCodeExecutionResultBlockParam object`

            - `type: "code_execution_result"`

            - `content: array of BetaCodeExecutionOutputBlockParam`

              - `type: "code_execution_output"`

              - `file_id: string`

            - `return_code: number`

            - `stderr: string`

            - `stdout: string`

          - `BetaEncryptedCodeExecutionResultBlockParam object`

            The output and exit code of Python code that Claude ran with the code execution tool, with standard output in encrypted form, sent back in a later request.

            - `type: "encrypted_code_execution_result"`

            - `content: array of BetaCodeExecutionOutputBlockParam`

              - `type: "code_execution_output"`

              - `file_id: string`

            - `encrypted_stdout: string`

            - `return_code: number`

            - `stderr: string`

        - `tool_use_id: string`

          pattern: ^srvtoolu_[a-zA-Z0-9_]+$

        - `cache_control: optional BetaCacheControlEphemeral or null`

          Create a cache control breakpoint at this content block.

      - `BetaBashCodeExecutionToolResultBlockParam object`

        - `type: "bash_code_execution_tool_result"`

        - `content: BetaBashCodeExecutionToolResultErrorParam or BetaBashCodeExecutionResultBlockParam`

          - `BetaBashCodeExecutionToolResultErrorParam object`

            - `type: "bash_code_execution_tool_result_error"`

            - `error_code: "invalid_tool_input" or "unavailable" or "too_many_requests" or 2 more`

              - `"invalid_tool_input"`

              - `"unavailable"`

              - `"too_many_requests"`

              - `"execution_time_exceeded"`

              - `"output_file_too_large"`

          - `BetaBashCodeExecutionResultBlockParam object`

            - `type: "bash_code_execution_result"`

            - `content: array of BetaBashCodeExecutionOutputBlockParam`

              - `type: "bash_code_execution_output"`

              - `file_id: string`

            - `return_code: number`

            - `stderr: string`

            - `stdout: string`

        - `tool_use_id: string`

          pattern: ^srvtoolu_[a-zA-Z0-9_]+$

        - `cache_control: optional BetaCacheControlEphemeral or null`

          Create a cache control breakpoint at this content block.

      - `BetaTextEditorCodeExecutionToolResultBlockParam object`

        - `type: "text_editor_code_execution_tool_result"`

        - `content: BetaTextEditorCodeExecutionToolResultErrorParam or BetaTextEditorCodeExecutionViewResultBlockParam or BetaTextEditorCodeExecutionCreateResultBlockParam or BetaTextEditorCodeExecutionStrReplaceResultBlockParam`

          - `BetaTextEditorCodeExecutionToolResultErrorParam object`

            - `type: "text_editor_code_execution_tool_result_error"`

            - `error_code: "invalid_tool_input" or "unavailable" or "too_many_requests" or 2 more`

              - `"invalid_tool_input"`

              - `"unavailable"`

              - `"too_many_requests"`

              - `"execution_time_exceeded"`

              - `"file_not_found"`

            - `error_message: optional string or null`

          - `BetaTextEditorCodeExecutionViewResultBlockParam object`

            - `type: "text_editor_code_execution_view_result"`

            - `content: string`

            - `file_type: "text" or "image" or "pdf"`

              - `"text"`

              - `"image"`

              - `"pdf"`

            - `num_lines: optional number or null`

            - `start_line: optional number or null`

            - `total_lines: optional number or null`

          - `BetaTextEditorCodeExecutionCreateResultBlockParam object`

            - `type: "text_editor_code_execution_create_result"`

            - `is_file_update: boolean`

          - `BetaTextEditorCodeExecutionStrReplaceResultBlockParam object`

            - `type: "text_editor_code_execution_str_replace_result"`

            - `lines: optional array of string or null`

            - `new_lines: optional number or null`

            - `new_start: optional number or null`

            - `old_lines: optional number or null`

            - `old_start: optional number or null`

        - `tool_use_id: string`

          pattern: ^srvtoolu_[a-zA-Z0-9_]+$

        - `cache_control: optional BetaCacheControlEphemeral or null`

          Create a cache control breakpoint at this content block.

      - `BetaToolSearchToolResultBlockParam object`

        - `type: "tool_search_tool_result"`

        - `content: BetaToolSearchToolResultErrorParam or BetaToolSearchToolSearchResultBlockParam`

          - `BetaToolSearchToolResultErrorParam object`

            - `type: "tool_search_tool_result_error"`

            - `error_code: "invalid_tool_input" or "unavailable" or "too_many_requests" or "execution_time_exceeded"`

              - `"invalid_tool_input"`

              - `"unavailable"`

              - `"too_many_requests"`

              - `"execution_time_exceeded"`

            - `error_message: optional string or null`

          - `BetaToolSearchToolSearchResultBlockParam object`

            - `type: "tool_search_tool_search_result"`

            - `tool_references: array of BetaToolReferenceBlockParam`

              - `type: "tool_reference"`

              - `tool_name: string`

                minLength: 1, maxLength: 256, pattern: ^[a-zA-Z0-9_-]{1,256}$

              - `cache_control: optional BetaCacheControlEphemeral or null`

                Create a cache control breakpoint at this content block.

        - `tool_use_id: string`

          pattern: ^srvtoolu_[a-zA-Z0-9_]+$

        - `cache_control: optional BetaCacheControlEphemeral or null`

          Create a cache control breakpoint at this content block.

      - `BetaMCPToolUseBlockParam object`

        - `type: "mcp_tool_use"`

        - `id: string`

          pattern: ^[a-zA-Z0-9_-]+$

        - `input: map[unknown]`

        - `name: string`

        - `server_name: string`

          The name of the MCP server

        - `cache_control: optional BetaCacheControlEphemeral or null`

          Create a cache control breakpoint at this content block.

      - `BetaRequestMCPToolResultBlockParam object`

        - `type: "mcp_tool_result"`

        - `tool_use_id: string`

          pattern: ^[a-zA-Z0-9_-]+$

        - `cache_control: optional BetaCacheControlEphemeral or null`

          Create a cache control breakpoint at this content block.

        - `content: optional string or array of BetaMCPToolResultContentParam`

          - `string`

          - `BetaMCPToolResultBlockParamContent = array of BetaMCPToolResultContentParam`

            - `BetaTextBlockParam object`

            - `BetaMCPToolResultImageBlockParam object`

              An image from an MCP tool's result, sent back from an earlier response.

              - `type: "image"`

              - `source: BetaBase64ImageSource`

                The image's media type and base64 data.

                - `BetaBase64ImageSource object`

              - `transformations: optional BetaImageTransformationsParam or null`

                Configures the transformations the server applies to this image before the model observes it.

        - `is_error: optional boolean`

      - `BetaContainerUploadBlockParam object`

        A content block that represents a file to be uploaded to the container
        Files uploaded via this block will be available in the container's input directory.

        - `type: "container_upload"`

        - `file_id: string`

        - `cache_control: optional BetaCacheControlEphemeral or null`

          Create a cache control breakpoint at this content block.

      - `BetaCompactionBlockParam object`

        A compaction block containing summary of previous context.

        Users should round-trip these blocks from responses to subsequent requests
        to maintain context across compaction boundaries.

        When content is None, the block represents a failed compaction. The server
        treats these as no-ops. Empty string content is not allowed.

        - `type: "compaction"`

        - `cache_control: optional BetaCacheControlEphemeral or null`

          Create a cache control breakpoint at this content block.

        - `content: optional string or null`

          Summary of previously compacted content, or null if compaction failed

        - `encrypted_content: optional string or null`

          Opaque metadata from prior compaction, to be round-tripped verbatim

        - `signature: optional string or null`

          The block's signature as returned, to be sent back verbatim

        - `tool_changes: optional array of BetaRequestToolAdditionBlock or BetaRequestToolRemovalBlock or null`

          The tool changes of the compacted range, as the server returned them on this block: the `tool_addition` and `tool_removal` entries that take the request's `tools` to the tool set in effect at the end of the range. Send them back unchanged with the block.

          - `BetaRequestToolAdditionBlock object`

            Mid-conversation directive to make a tool available.

            `tool` is a reference to a tool (or MCP toolset) declared in the
            request's `tools`. Under the `inline-tools-2026-09-15` beta it may
            instead be a reference to a tool defined earlier in `messages`, or a
            `tool_definition` object that carries an inline tool definition in
            `definition` (the same object a `tools` entry holds). An `mcp_toolset`
            definition also requires `mcp-client-2026-09-15` or a later MCP beta. The tool is
            offered to the model from this point in the conversation onward.

            - `type: "tool_addition"`

            - `tool: BetaToolChangeToolReference or BetaToolChangeMCPToolReference or BetaToolChangeMCPToolsetReference or BetaToolChangeToolDefinitionParam`

              - `BetaToolChangeToolReference object`

                Reference to a single tool, by the name the model uses to call it: a
                tool declared in `tools` or defined by an earlier `tool_addition`
                block. Does not accept the composed `{server}_{name}` form the server
                assigns to MCP-resolved tools; use `mcp_tool_reference` or
                `mcp_toolset_reference` for those.

                - `type: "tool_reference"`

                - `name: string`

                  pattern: ^[a-zA-Z0-9_-]{1,128}$

              - `BetaToolChangeMCPToolReference object`

                Reference to a single MCP tool by its server and remote name; the
                same `server_name`/`name` pair `mcp_tool_use` carries.

                - `type: "mcp_tool_reference"`

                - `name: string`

                - `server_name: string`

              - `BetaToolChangeMCPToolsetReference object`

                Reference to every tool in the named MCP server's toolset.

                - `type: "mcp_toolset_reference"`

                - `server_name: string`

              - `BetaToolChangeToolDefinitionParam object`

                A tool defined by value: `definition` is a `tools` entry (any kind
                `tools` accepts, an MCP toolset included). An `mcp_toolset` given here
                also requires `mcp-client-2026-09-15` or a later MCP beta.

                - `type: "tool_definition"`

                - `definition: BetaToolUnion`

                  - `BetaTool object`

                    - `type: optional "custom" or null`

                    - `input_schema: object`

                      [JSON schema](https://json-schema.org/draft/2020-12) for this tool's input.

                      This defines the shape of the `input` that your tool accepts and that the model will produce.

                      - `type: "object"`

                      - `properties: optional map[unknown] or null`

                      - `required: optional array of string or null`

                    - `name: string`

                      Name of the tool.

                      This is how the tool will be called by the model and in `tool_use` blocks.

                      minLength: 1, maxLength: 128, pattern: ^[a-zA-Z0-9_-]{1,128}$

                    - `allowed_callers: optional array of "direct" or "code_execution_20250825" or "code_execution_20260120" or "code_execution_20260521"`

                      - `"direct"`

                      - `"code_execution_20250825"`

                      - `"code_execution_20260120"`

                      - `"code_execution_20260521"`

                    - `cache_control: optional BetaCacheControlEphemeral or null`

                      Create a cache control breakpoint at this content block.

                    - `defer_loading: optional boolean`

                      If true, tool will not be included in initial system prompt. Only loaded when returned via tool_reference from tool search.

                    - `description: optional string`

                      Description of what this tool does.

                      Tool descriptions should be as detailed as possible. The more information that the model has about what the tool is and how to use it, the better it will perform. You can use natural language descriptions to reinforce important aspects of the tool input JSON schema.

                    - `eager_input_streaming: optional boolean or null`

                      Enable eager input streaming for this tool. When true, tool input parameters will be streamed incrementally as they are generated, and types will be inferred on-the-fly rather than buffering the full JSON output. When false, streaming is disabled for this tool even if the fine-grained-tool-streaming beta is active. When null (default), uses the default behavior based on beta headers.

                    - `input_examples: optional array of map[unknown]`

                    - `strict: optional boolean`

                      When true, guarantees schema validation on tool names and inputs

                  - `BetaToolBash20241022 object`

                    - `type: "bash_20241022"`

                    - `name: "bash"`

                      Name of the tool.

                      This is how the tool will be called by the model and in `tool_use` blocks.

                    - `allowed_callers: optional array of "direct" or "code_execution_20250825" or "code_execution_20260120" or "code_execution_20260521"`

                      - `"direct"`

                      - `"code_execution_20250825"`

                      - `"code_execution_20260120"`

                      - `"code_execution_20260521"`

                    - `cache_control: optional BetaCacheControlEphemeral or null`

                      Create a cache control breakpoint at this content block.

                    - `defer_loading: optional boolean`

                      If true, tool will not be included in initial system prompt. Only loaded when returned via tool_reference from tool search.

                    - `input_examples: optional array of map[unknown]`

                    - `strict: optional boolean`

                      When true, guarantees schema validation on tool names and inputs

                  - `BetaToolBash20250124 object`

                    - `type: "bash_20250124"`

                    - `name: "bash"`

                      Name of the tool.

                      This is how the tool will be called by the model and in `tool_use` blocks.

                    - `allowed_callers: optional array of "direct" or "code_execution_20250825" or "code_execution_20260120" or "code_execution_20260521"`

                      - `"direct"`

                      - `"code_execution_20250825"`

                      - `"code_execution_20260120"`

                      - `"code_execution_20260521"`

                    - `cache_control: optional BetaCacheControlEphemeral or null`

                      Create a cache control breakpoint at this content block.

                    - `defer_loading: optional boolean`

                      If true, tool will not be included in initial system prompt. Only loaded when returned via tool_reference from tool search.

                    - `input_examples: optional array of map[unknown]`

                    - `strict: optional boolean`

                      When true, guarantees schema validation on tool names and inputs

                  - `BetaCodeExecutionTool20250522 object`

                    - `type: "code_execution_20250522"`

                    - `name: "code_execution"`

                      Name of the tool.

                      This is how the tool will be called by the model and in `tool_use` blocks.

                    - `allowed_callers: optional array of "direct" or "code_execution_20250825" or "code_execution_20260120" or "code_execution_20260521"`

                      - `"direct"`

                      - `"code_execution_20250825"`

                      - `"code_execution_20260120"`

                      - `"code_execution_20260521"`

                    - `cache_control: optional BetaCacheControlEphemeral or null`

                      Create a cache control breakpoint at this content block.

                    - `defer_loading: optional boolean`

                      If true, tool will not be included in initial system prompt. Only loaded when returned via tool_reference from tool search.

                    - `strict: optional boolean`

                      When true, guarantees schema validation on tool names and inputs

                  - `BetaCodeExecutionTool20250825 object`

                    - `type: "code_execution_20250825"`

                    - `name: "code_execution"`

                      Name of the tool.

                      This is how the tool will be called by the model and in `tool_use` blocks.

                    - `allowed_callers: optional array of "direct" or "code_execution_20250825" or "code_execution_20260120" or "code_execution_20260521"`

                      - `"direct"`

                      - `"code_execution_20250825"`

                      - `"code_execution_20260120"`

                      - `"code_execution_20260521"`

                    - `cache_control: optional BetaCacheControlEphemeral or null`

                      Create a cache control breakpoint at this content block.

                    - `defer_loading: optional boolean`

                      If true, tool will not be included in initial system prompt. Only loaded when returned via tool_reference from tool search.

                    - `strict: optional boolean`

                      When true, guarantees schema validation on tool names and inputs

                  - `BetaCodeExecutionTool20260120 object`

                    A `tools` entry for the code execution tool, version `code_execution_20260120`. It adds REPL state persistence to version `code_execution_20250825`.

                    REPL state persistence applies with programmatic tool calling. With it, the Python interpreter state, such as variable bindings, persists across requests that reuse the container.

                    See the [code execution tool guide](https://platform.claude.com/docs/en/agents-and-tools/tool-use/code-execution-tool?sdk=http#tool-versions) to learn what each tool version adds.

                    - `type: "code_execution_20260120"`

                    - `name: "code_execution"`

                      Name of the tool.

                      This is how the tool will be called by the model and in `tool_use` blocks.

                    - `allowed_callers: optional array of "direct" or "code_execution_20250825" or "code_execution_20260120" or "code_execution_20260521"`

                      - `"direct"`

                      - `"code_execution_20250825"`

                      - `"code_execution_20260120"`

                      - `"code_execution_20260521"`

                    - `cache_control: optional BetaCacheControlEphemeral or null`

                      Create a cache control breakpoint at this content block.

                    - `defer_loading: optional boolean`

                      If true, tool will not be included in initial system prompt. Only loaded when returned via tool_reference from tool search.

                    - `strict: optional boolean`

                      When true, guarantees schema validation on tool names and inputs

                  - `BetaCodeExecutionTool20260521 object`

                    Code execution tool with REPL state persistence.

                    - `type: "code_execution_20260521"`

                    - `name: "code_execution"`

                      Name of the tool.

                      This is how the tool will be called by the model and in `tool_use` blocks.

                    - `allowed_callers: optional array of "direct" or "code_execution_20250825" or "code_execution_20260120" or "code_execution_20260521"`

                      - `"direct"`

                      - `"code_execution_20250825"`

                      - `"code_execution_20260120"`

                      - `"code_execution_20260521"`

                    - `cache_control: optional BetaCacheControlEphemeral or null`

                      Create a cache control breakpoint at this content block.

                    - `defer_loading: optional boolean`

                      If true, tool will not be included in initial system prompt. Only loaded when returned via tool_reference from tool search.

                    - `strict: optional boolean`

                      When true, guarantees schema validation on tool names and inputs

                  - `BetaBrowserToolset20260801 object`

                    The browser toolset: a single `tools[]` entry (carrying no
                    `name`) that declares the browser tool family. The model is served
                    the family's tool with any members disabled via `configs` removed
                    from its schema.

                    - `type: "browser_toolset_20260801"`

                    - `cache_control: optional BetaCacheControlEphemeral or null`

                      Create a cache control breakpoint at this content block.

                    - `configs: optional BetaBrowserToolsetConfigs or null`

                      Sparse per-member overrides, keyed by member name. Absent, null, and {} are equivalent; a member's defaults apply wherever its key is absent.

                      - `type: optional BetaBrowserTypeConfig or null`

                        `type`'s config overrides.

                        - `defer_loading: optional boolean or null`

                          Defer loading for this member. Must resolve to the same value on every enabled member of the toolset.

                        - `enabled: optional boolean or null`

                          Whether this member is offered to the model. Default is per member, per the toolset's documentation. A member whose enabled resolves false is withheld from the served schema.

                      - `close_tab: optional BetaBrowserCloseTabConfig or null`

                        `close_tab`'s config overrides.

                        - `defer_loading: optional boolean or null`

                          Defer loading for this member. Must resolve to the same value on every enabled member of the toolset.

                        - `enabled: optional boolean or null`

                          Whether this member is offered to the model. Default is per member, per the toolset's documentation. A member whose enabled resolves false is withheld from the served schema.

                      - `double_click: optional BetaBrowserDoubleClickConfig or null`

                        `double_click`'s config overrides.

                        - `defer_loading: optional boolean or null`

                          Defer loading for this member. Must resolve to the same value on every enabled member of the toolset.

                        - `enabled: optional boolean or null`

                          Whether this member is offered to the model. Default is per member, per the toolset's documentation. A member whose enabled resolves false is withheld from the served schema.

                      - `file_upload: optional BetaBrowserFileUploadConfig or null`

                        `file_upload`'s config overrides.

                        - `defer_loading: optional boolean or null`

                          Defer loading for this member. Must resolve to the same value on every enabled member of the toolset.

                        - `enabled: optional boolean or null`

                          Whether this member is offered to the model. Default is per member, per the toolset's documentation. A member whose enabled resolves false is withheld from the served schema.

                      - `find: optional BetaBrowserFindConfig or null`

                        `find`'s config overrides.

                        - `defer_loading: optional boolean or null`

                          Defer loading for this member. Must resolve to the same value on every enabled member of the toolset.

                        - `enabled: optional boolean or null`

                          Whether this member is offered to the model. Default is per member, per the toolset's documentation. A member whose enabled resolves false is withheld from the served schema.

                      - `form_input: optional BetaBrowserFormInputConfig or null`

                        `form_input`'s config overrides.

                        - `defer_loading: optional boolean or null`

                          Defer loading for this member. Must resolve to the same value on every enabled member of the toolset.

                        - `enabled: optional boolean or null`

                          Whether this member is offered to the model. Default is per member, per the toolset's documentation. A member whose enabled resolves false is withheld from the served schema.

                      - `get_page_text: optional BetaBrowserGetPageTextConfig or null`

                        `get_page_text`'s config overrides.

                        - `defer_loading: optional boolean or null`

                          Defer loading for this member. Must resolve to the same value on every enabled member of the toolset.

                        - `enabled: optional boolean or null`

                          Whether this member is offered to the model. Default is per member, per the toolset's documentation. A member whose enabled resolves false is withheld from the served schema.

                      - `hold_key: optional BetaBrowserHoldKeyConfig or null`

                        `hold_key`'s config overrides.

                        - `defer_loading: optional boolean or null`

                          Defer loading for this member. Must resolve to the same value on every enabled member of the toolset.

                        - `enabled: optional boolean or null`

                          Whether this member is offered to the model. Default is per member, per the toolset's documentation. A member whose enabled resolves false is withheld from the served schema.

                      - `hover: optional BetaBrowserHoverConfig or null`

                        `hover`'s config overrides.

                        - `defer_loading: optional boolean or null`

                          Defer loading for this member. Must resolve to the same value on every enabled member of the toolset.

                        - `enabled: optional boolean or null`

                          Whether this member is offered to the model. Default is per member, per the toolset's documentation. A member whose enabled resolves false is withheld from the served schema.

                      - `javascript_exec: optional BetaBrowserJavaScriptExecConfig or null`

                        `javascript_exec`'s config overrides.

                        - `defer_loading: optional boolean or null`

                          Defer loading for this member. Must resolve to the same value on every enabled member of the toolset.

                        - `enabled: optional boolean or null`

                          Whether this member is offered to the model. Default is per member, per the toolset's documentation. A member whose enabled resolves false is withheld from the served schema.

                      - `key: optional BetaBrowserKeyConfig or null`

                        `key`'s config overrides.

                        - `defer_loading: optional boolean or null`

                          Defer loading for this member. Must resolve to the same value on every enabled member of the toolset.

                        - `enabled: optional boolean or null`

                          Whether this member is offered to the model. Default is per member, per the toolset's documentation. A member whose enabled resolves false is withheld from the served schema.

                      - `left_click: optional BetaBrowserLeftClickConfig or null`

                        `left_click`'s config overrides.

                        - `defer_loading: optional boolean or null`

                          Defer loading for this member. Must resolve to the same value on every enabled member of the toolset.

                        - `enabled: optional boolean or null`

                          Whether this member is offered to the model. Default is per member, per the toolset's documentation. A member whose enabled resolves false is withheld from the served schema.

                      - `left_click_drag: optional BetaBrowserLeftClickDragConfig or null`

                        `left_click_drag`'s config overrides.

                        - `defer_loading: optional boolean or null`

                          Defer loading for this member. Must resolve to the same value on every enabled member of the toolset.

                        - `enabled: optional boolean or null`

                          Whether this member is offered to the model. Default is per member, per the toolset's documentation. A member whose enabled resolves false is withheld from the served schema.

                      - `left_mouse_down: optional BetaBrowserLeftMouseDownConfig or null`

                        `left_mouse_down`'s config overrides.

                        - `defer_loading: optional boolean or null`

                          Defer loading for this member. Must resolve to the same value on every enabled member of the toolset.

                        - `enabled: optional boolean or null`

                          Whether this member is offered to the model. Default is per member, per the toolset's documentation. A member whose enabled resolves false is withheld from the served schema.

                      - `left_mouse_up: optional BetaBrowserLeftMouseUpConfig or null`

                        `left_mouse_up`'s config overrides.

                        - `defer_loading: optional boolean or null`

                          Defer loading for this member. Must resolve to the same value on every enabled member of the toolset.

                        - `enabled: optional boolean or null`

                          Whether this member is offered to the model. Default is per member, per the toolset's documentation. A member whose enabled resolves false is withheld from the served schema.

                      - `list_tabs: optional BetaBrowserListTabsConfig or null`

                        `list_tabs`'s config overrides.

                        - `defer_loading: optional boolean or null`

                          Defer loading for this member. Must resolve to the same value on every enabled member of the toolset.

                        - `enabled: optional boolean or null`

                          Whether this member is offered to the model. Default is per member, per the toolset's documentation. A member whose enabled resolves false is withheld from the served schema.

                      - `middle_click: optional BetaBrowserMiddleClickConfig or null`

                        `middle_click`'s config overrides.

                        - `defer_loading: optional boolean or null`

                          Defer loading for this member. Must resolve to the same value on every enabled member of the toolset.

                        - `enabled: optional boolean or null`

                          Whether this member is offered to the model. Default is per member, per the toolset's documentation. A member whose enabled resolves false is withheld from the served schema.

                      - `mouse_move: optional BetaBrowserMouseMoveConfig or null`

                        `mouse_move`'s config overrides.

                        - `defer_loading: optional boolean or null`

                          Defer loading for this member. Must resolve to the same value on every enabled member of the toolset.

                        - `enabled: optional boolean or null`

                          Whether this member is offered to the model. Default is per member, per the toolset's documentation. A member whose enabled resolves false is withheld from the served schema.

                      - `navigate: optional BetaBrowserNavigateConfig or null`

                        `navigate`'s config overrides.

                        - `defer_loading: optional boolean or null`

                          Defer loading for this member. Must resolve to the same value on every enabled member of the toolset.

                        - `enabled: optional boolean or null`

                          Whether this member is offered to the model. Default is per member, per the toolset's documentation. A member whose enabled resolves false is withheld from the served schema.

                      - `new_tab: optional BetaBrowserNewTabConfig or null`

                        `new_tab`'s config overrides.

                        - `defer_loading: optional boolean or null`

                          Defer loading for this member. Must resolve to the same value on every enabled member of the toolset.

                        - `enabled: optional boolean or null`

                          Whether this member is offered to the model. Default is per member, per the toolset's documentation. A member whose enabled resolves false is withheld from the served schema.

                      - `read_console: optional BetaBrowserReadConsoleConfig or null`

                        `read_console`'s config overrides.

                        - `defer_loading: optional boolean or null`

                          Defer loading for this member. Must resolve to the same value on every enabled member of the toolset.

                        - `enabled: optional boolean or null`

                          Whether this member is offered to the model. Default is per member, per the toolset's documentation. A member whose enabled resolves false is withheld from the served schema.

                      - `read_network: optional BetaBrowserReadNetworkConfig or null`

                        `read_network`'s config overrides.

                        - `defer_loading: optional boolean or null`

                          Defer loading for this member. Must resolve to the same value on every enabled member of the toolset.

                        - `enabled: optional boolean or null`

                          Whether this member is offered to the model. Default is per member, per the toolset's documentation. A member whose enabled resolves false is withheld from the served schema.

                      - `read_page: optional BetaBrowserReadPageConfig or null`

                        `read_page`'s config overrides.

                        - `defer_loading: optional boolean or null`

                          Defer loading for this member. Must resolve to the same value on every enabled member of the toolset.

                        - `enabled: optional boolean or null`

                          Whether this member is offered to the model. Default is per member, per the toolset's documentation. A member whose enabled resolves false is withheld from the served schema.

                      - `right_click: optional BetaBrowserRightClickConfig or null`

                        `right_click`'s config overrides.

                        - `defer_loading: optional boolean or null`

                          Defer loading for this member. Must resolve to the same value on every enabled member of the toolset.

                        - `enabled: optional boolean or null`

                          Whether this member is offered to the model. Default is per member, per the toolset's documentation. A member whose enabled resolves false is withheld from the served schema.

                      - `screenshot: optional BetaBrowserScreenshotConfig or null`

                        `screenshot`'s config overrides.

                        - `defer_loading: optional boolean or null`

                          Defer loading for this member. Must resolve to the same value on every enabled member of the toolset.

                        - `enabled: optional boolean or null`

                          Whether this member is offered to the model. Default is per member, per the toolset's documentation. A member whose enabled resolves false is withheld from the served schema.

                      - `scroll: optional BetaBrowserScrollConfig or null`

                        `scroll`'s config overrides.

                        - `defer_loading: optional boolean or null`

                          Defer loading for this member. Must resolve to the same value on every enabled member of the toolset.

                        - `enabled: optional boolean or null`

                          Whether this member is offered to the model. Default is per member, per the toolset's documentation. A member whose enabled resolves false is withheld from the served schema.

                      - `scroll_to: optional BetaBrowserScrollToConfig or null`

                        `scroll_to`'s config overrides.

                        - `defer_loading: optional boolean or null`

                          Defer loading for this member. Must resolve to the same value on every enabled member of the toolset.

                        - `enabled: optional boolean or null`

                          Whether this member is offered to the model. Default is per member, per the toolset's documentation. A member whose enabled resolves false is withheld from the served schema.

                      - `switch_tab: optional BetaBrowserSwitchTabConfig or null`

                        `switch_tab`'s config overrides.

                        - `defer_loading: optional boolean or null`

                          Defer loading for this member. Must resolve to the same value on every enabled member of the toolset.

                        - `enabled: optional boolean or null`

                          Whether this member is offered to the model. Default is per member, per the toolset's documentation. A member whose enabled resolves false is withheld from the served schema.

                      - `triple_click: optional BetaBrowserTripleClickConfig or null`

                        `triple_click`'s config overrides.

                        - `defer_loading: optional boolean or null`

                          Defer loading for this member. Must resolve to the same value on every enabled member of the toolset.

                        - `enabled: optional boolean or null`

                          Whether this member is offered to the model. Default is per member, per the toolset's documentation. A member whose enabled resolves false is withheld from the served schema.

                      - `wait: optional BetaBrowserWaitConfig or null`

                        `wait`'s config overrides.

                        - `defer_loading: optional boolean or null`

                          Defer loading for this member. Must resolve to the same value on every enabled member of the toolset.

                        - `enabled: optional boolean or null`

                          Whether this member is offered to the model. Default is per member, per the toolset's documentation. A member whose enabled resolves false is withheld from the served schema.

                      - `zoom: optional BetaBrowserZoomConfig or null`

                        `zoom`'s config overrides.

                        - `defer_loading: optional boolean or null`

                          Defer loading for this member. Must resolve to the same value on every enabled member of the toolset.

                        - `enabled: optional boolean or null`

                          Whether this member is offered to the model. Default is per member, per the toolset's documentation. A member whose enabled resolves false is withheld from the served schema.

                  - `BetaToolComputerUse20241022 object`

                    - `type: "computer_20241022"`

                    - `display_height_px: number`

                      The height of the display in pixels.

                      minimum: 1

                    - `display_width_px: number`

                      The width of the display in pixels.

                      minimum: 1

                    - `name: "computer"`

                      Name of the tool.

                      This is how the tool will be called by the model and in `tool_use` blocks.

                    - `allowed_callers: optional array of "direct" or "code_execution_20250825" or "code_execution_20260120" or "code_execution_20260521"`

                      - `"direct"`

                      - `"code_execution_20250825"`

                      - `"code_execution_20260120"`

                      - `"code_execution_20260521"`

                    - `cache_control: optional BetaCacheControlEphemeral or null`

                      Create a cache control breakpoint at this content block.

                    - `defer_loading: optional boolean`

                      If true, tool will not be included in initial system prompt. Only loaded when returned via tool_reference from tool search.

                    - `display_number: optional number or null`

                      The X11 display number (e.g. 0, 1) for the display.

                      minimum: 0

                    - `input_examples: optional array of map[unknown]`

                    - `strict: optional boolean`

                      When true, guarantees schema validation on tool names and inputs

                  - `BetaMemoryTool20250818 object`

                    - `type: "memory_20250818"`

                    - `name: "memory"`

                      Name of the tool.

                      This is how the tool will be called by the model and in `tool_use` blocks.

                    - `allowed_callers: optional array of "direct" or "code_execution_20250825" or "code_execution_20260120" or "code_execution_20260521"`

                      - `"direct"`

                      - `"code_execution_20250825"`

                      - `"code_execution_20260120"`

                      - `"code_execution_20260521"`

                    - `cache_control: optional BetaCacheControlEphemeral or null`

                      Create a cache control breakpoint at this content block.

                    - `defer_loading: optional boolean`

                      If true, tool will not be included in initial system prompt. Only loaded when returned via tool_reference from tool search.

                    - `input_examples: optional array of map[unknown]`

                    - `strict: optional boolean`

                      When true, guarantees schema validation on tool names and inputs

                  - `BetaToolComputerUse20250124 object`

                    - `type: "computer_20250124"`

                    - `display_height_px: number`

                      The height of the display in pixels.

                      minimum: 1

                    - `display_width_px: number`

                      The width of the display in pixels.

                      minimum: 1

                    - `name: "computer"`

                      Name of the tool.

                      This is how the tool will be called by the model and in `tool_use` blocks.

                    - `allowed_callers: optional array of "direct" or "code_execution_20250825" or "code_execution_20260120" or "code_execution_20260521"`

                      - `"direct"`

                      - `"code_execution_20250825"`

                      - `"code_execution_20260120"`

                      - `"code_execution_20260521"`

                    - `cache_control: optional BetaCacheControlEphemeral or null`

                      Create a cache control breakpoint at this content block.

                    - `defer_loading: optional boolean`

                      If true, tool will not be included in initial system prompt. Only loaded when returned via tool_reference from tool search.

                    - `display_number: optional number or null`

                      The X11 display number (e.g. 0, 1) for the display.

                      minimum: 0

                    - `input_examples: optional array of map[unknown]`

                    - `strict: optional boolean`

                      When true, guarantees schema validation on tool names and inputs

                  - `BetaToolTextEditor20241022 object`

                    - `type: "text_editor_20241022"`

                    - `name: "str_replace_editor"`

                      Name of the tool.

                      This is how the tool will be called by the model and in `tool_use` blocks.

                    - `allowed_callers: optional array of "direct" or "code_execution_20250825" or "code_execution_20260120" or "code_execution_20260521"`

                      - `"direct"`

                      - `"code_execution_20250825"`

                      - `"code_execution_20260120"`

                      - `"code_execution_20260521"`

                    - `cache_control: optional BetaCacheControlEphemeral or null`

                      Create a cache control breakpoint at this content block.

                    - `defer_loading: optional boolean`

                      If true, tool will not be included in initial system prompt. Only loaded when returned via tool_reference from tool search.

                    - `input_examples: optional array of map[unknown]`

                    - `strict: optional boolean`

                      When true, guarantees schema validation on tool names and inputs

                  - `BetaToolComputerUse20251124 object`

                    - `type: "computer_20251124"`

                    - `display_height_px: number`

                      The height of the display in pixels.

                      minimum: 1

                    - `display_width_px: number`

                      The width of the display in pixels.

                      minimum: 1

                    - `name: "computer"`

                      Name of the tool.

                      This is how the tool will be called by the model and in `tool_use` blocks.

                    - `allowed_callers: optional array of "direct" or "code_execution_20250825" or "code_execution_20260120" or "code_execution_20260521"`

                      - `"direct"`

                      - `"code_execution_20250825"`

                      - `"code_execution_20260120"`

                      - `"code_execution_20260521"`

                    - `cache_control: optional BetaCacheControlEphemeral or null`

                      Create a cache control breakpoint at this content block.

                    - `defer_loading: optional boolean`

                      If true, tool will not be included in initial system prompt. Only loaded when returned via tool_reference from tool search.

                    - `display_number: optional number or null`

                      The X11 display number (e.g. 0, 1) for the display.

                      minimum: 0

                    - `enable_zoom: optional boolean`

                      Whether to enable an action to take a zoomed-in screenshot of the screen.

                    - `input_examples: optional array of map[unknown]`

                    - `strict: optional boolean`

                      When true, guarantees schema validation on tool names and inputs

                  - `BetaComputerToolset20260801 object`

                    The computer toolset: a single `tools[]` entry (carrying no
                    `name`) that declares the computer tool family. The model is
                    served the family's tool with any members disabled via `configs`
                    removed from its schema. Every member is enabled by default, zoom
                    included. The single-tool options `display_number` and
                    `enable_zoom` are not fields of a toolset entry — it carries only
                    `type`, `configs`, and `cache_control`; zoom is controlled
                    via `configs.zoom.enabled`.

                    - `type: "computer_toolset_20260801"`

                    - `cache_control: optional BetaCacheControlEphemeral or null`

                      Create a cache control breakpoint at this content block.

                    - `configs: optional BetaComputerToolsetConfigs or null`

                      Sparse per-member overrides, keyed by member name. Absent, null, and {} are equivalent; a member's defaults apply wherever its key is absent.

                      - `type: optional BetaComputerTypeConfig or null`

                        `type`'s config overrides.

                        - `defer_loading: optional boolean or null`

                          Defer loading for this member. Must resolve to the same value on every enabled member of the toolset.

                        - `enabled: optional boolean or null`

                          Whether this member is offered to the model. Default is per member, per the toolset's documentation. A member whose enabled resolves false is withheld from the served schema.

                      - `cursor_position: optional BetaComputerCursorPositionConfig or null`

                        `cursor_position`'s config overrides.

                        - `defer_loading: optional boolean or null`

                          Defer loading for this member. Must resolve to the same value on every enabled member of the toolset.

                        - `enabled: optional boolean or null`

                          Whether this member is offered to the model. Default is per member, per the toolset's documentation. A member whose enabled resolves false is withheld from the served schema.

                      - `double_click: optional BetaComputerDoubleClickConfig or null`

                        `double_click`'s config overrides.

                        - `defer_loading: optional boolean or null`

                          Defer loading for this member. Must resolve to the same value on every enabled member of the toolset.

                        - `enabled: optional boolean or null`

                          Whether this member is offered to the model. Default is per member, per the toolset's documentation. A member whose enabled resolves false is withheld from the served schema.

                      - `hold_key: optional BetaComputerHoldKeyConfig or null`

                        `hold_key`'s config overrides.

                        - `defer_loading: optional boolean or null`

                          Defer loading for this member. Must resolve to the same value on every enabled member of the toolset.

                        - `enabled: optional boolean or null`

                          Whether this member is offered to the model. Default is per member, per the toolset's documentation. A member whose enabled resolves false is withheld from the served schema.

                      - `key: optional BetaComputerKeyConfig or null`

                        `key`'s config overrides.

                        - `defer_loading: optional boolean or null`

                          Defer loading for this member. Must resolve to the same value on every enabled member of the toolset.

                        - `enabled: optional boolean or null`

                          Whether this member is offered to the model. Default is per member, per the toolset's documentation. A member whose enabled resolves false is withheld from the served schema.

                      - `left_click: optional BetaComputerLeftClickConfig or null`

                        `left_click`'s config overrides.

                        - `defer_loading: optional boolean or null`

                          Defer loading for this member. Must resolve to the same value on every enabled member of the toolset.

                        - `enabled: optional boolean or null`

                          Whether this member is offered to the model. Default is per member, per the toolset's documentation. A member whose enabled resolves false is withheld from the served schema.

                      - `left_click_drag: optional BetaComputerLeftClickDragConfig or null`

                        `left_click_drag`'s config overrides.

                        - `defer_loading: optional boolean or null`

                          Defer loading for this member. Must resolve to the same value on every enabled member of the toolset.

                        - `enabled: optional boolean or null`

                          Whether this member is offered to the model. Default is per member, per the toolset's documentation. A member whose enabled resolves false is withheld from the served schema.

                      - `left_mouse_down: optional BetaComputerLeftMouseDownConfig or null`

                        `left_mouse_down`'s config overrides.

                        - `defer_loading: optional boolean or null`

                          Defer loading for this member. Must resolve to the same value on every enabled member of the toolset.

                        - `enabled: optional boolean or null`

                          Whether this member is offered to the model. Default is per member, per the toolset's documentation. A member whose enabled resolves false is withheld from the served schema.

                      - `left_mouse_up: optional BetaComputerLeftMouseUpConfig or null`

                        `left_mouse_up`'s config overrides.

                        - `defer_loading: optional boolean or null`

                          Defer loading for this member. Must resolve to the same value on every enabled member of the toolset.

                        - `enabled: optional boolean or null`

                          Whether this member is offered to the model. Default is per member, per the toolset's documentation. A member whose enabled resolves false is withheld from the served schema.

                      - `middle_click: optional BetaComputerMiddleClickConfig or null`

                        `middle_click`'s config overrides.

                        - `defer_loading: optional boolean or null`

                          Defer loading for this member. Must resolve to the same value on every enabled member of the toolset.

                        - `enabled: optional boolean or null`

                          Whether this member is offered to the model. Default is per member, per the toolset's documentation. A member whose enabled resolves false is withheld from the served schema.

                      - `mouse_move: optional BetaComputerMouseMoveConfig or null`

                        `mouse_move`'s config overrides.

                        - `defer_loading: optional boolean or null`

                          Defer loading for this member. Must resolve to the same value on every enabled member of the toolset.

                        - `enabled: optional boolean or null`

                          Whether this member is offered to the model. Default is per member, per the toolset's documentation. A member whose enabled resolves false is withheld from the served schema.

                      - `right_click: optional BetaComputerRightClickConfig or null`

                        `right_click`'s config overrides.

                        - `defer_loading: optional boolean or null`

                          Defer loading for this member. Must resolve to the same value on every enabled member of the toolset.

                        - `enabled: optional boolean or null`

                          Whether this member is offered to the model. Default is per member, per the toolset's documentation. A member whose enabled resolves false is withheld from the served schema.

                      - `screenshot: optional BetaComputerScreenshotConfig or null`

                        `screenshot`'s config overrides.

                        - `defer_loading: optional boolean or null`

                          Defer loading for this member. Must resolve to the same value on every enabled member of the toolset.

                        - `enabled: optional boolean or null`

                          Whether this member is offered to the model. Default is per member, per the toolset's documentation. A member whose enabled resolves false is withheld from the served schema.

                      - `scroll: optional BetaComputerScrollConfig or null`

                        `scroll`'s config overrides.

                        - `defer_loading: optional boolean or null`

                          Defer loading for this member. Must resolve to the same value on every enabled member of the toolset.

                        - `enabled: optional boolean or null`

                          Whether this member is offered to the model. Default is per member, per the toolset's documentation. A member whose enabled resolves false is withheld from the served schema.

                      - `triple_click: optional BetaComputerTripleClickConfig or null`

                        `triple_click`'s config overrides.

                        - `defer_loading: optional boolean or null`

                          Defer loading for this member. Must resolve to the same value on every enabled member of the toolset.

                        - `enabled: optional boolean or null`

                          Whether this member is offered to the model. Default is per member, per the toolset's documentation. A member whose enabled resolves false is withheld from the served schema.

                      - `wait: optional BetaComputerWaitConfig or null`

                        `wait`'s config overrides.

                        - `defer_loading: optional boolean or null`

                          Defer loading for this member. Must resolve to the same value on every enabled member of the toolset.

                        - `enabled: optional boolean or null`

                          Whether this member is offered to the model. Default is per member, per the toolset's documentation. A member whose enabled resolves false is withheld from the served schema.

                      - `zoom: optional BetaComputerZoomConfig or null`

                        `zoom`'s config overrides.

                        - `defer_loading: optional boolean or null`

                          Defer loading for this member. Must resolve to the same value on every enabled member of the toolset.

                        - `enabled: optional boolean or null`

                          Whether this member is offered to the model. Default is per member, per the toolset's documentation. A member whose enabled resolves false is withheld from the served schema.

                  - `BetaToolTextEditor20250124 object`

                    - `type: "text_editor_20250124"`

                    - `name: "str_replace_editor"`

                      Name of the tool.

                      This is how the tool will be called by the model and in `tool_use` blocks.

                    - `allowed_callers: optional array of "direct" or "code_execution_20250825" or "code_execution_20260120" or "code_execution_20260521"`

                      - `"direct"`

                      - `"code_execution_20250825"`

                      - `"code_execution_20260120"`

                      - `"code_execution_20260521"`

                    - `cache_control: optional BetaCacheControlEphemeral or null`

                      Create a cache control breakpoint at this content block.

                    - `defer_loading: optional boolean`

                      If true, tool will not be included in initial system prompt. Only loaded when returned via tool_reference from tool search.

                    - `input_examples: optional array of map[unknown]`

                    - `strict: optional boolean`

                      When true, guarantees schema validation on tool names and inputs

                  - `BetaToolTextEditor20250429 object`

                    - `type: "text_editor_20250429"`

                    - `name: "str_replace_based_edit_tool"`

                      Name of the tool.

                      This is how the tool will be called by the model and in `tool_use` blocks.

                    - `allowed_callers: optional array of "direct" or "code_execution_20250825" or "code_execution_20260120" or "code_execution_20260521"`

                      - `"direct"`

                      - `"code_execution_20250825"`

                      - `"code_execution_20260120"`

                      - `"code_execution_20260521"`

                    - `cache_control: optional BetaCacheControlEphemeral or null`

                      Create a cache control breakpoint at this content block.

                    - `defer_loading: optional boolean`

                      If true, tool will not be included in initial system prompt. Only loaded when returned via tool_reference from tool search.

                    - `input_examples: optional array of map[unknown]`

                    - `strict: optional boolean`

                      When true, guarantees schema validation on tool names and inputs

                  - `BetaToolTextEditor20250728 object`

                    - `type: "text_editor_20250728"`

                    - `name: "str_replace_based_edit_tool"`

                      Name of the tool.

                      This is how the tool will be called by the model and in `tool_use` blocks.

                    - `allowed_callers: optional array of "direct" or "code_execution_20250825" or "code_execution_20260120" or "code_execution_20260521"`

                      - `"direct"`

                      - `"code_execution_20250825"`

                      - `"code_execution_20260120"`

                      - `"code_execution_20260521"`

                    - `cache_control: optional BetaCacheControlEphemeral or null`

                      Create a cache control breakpoint at this content block.

                    - `defer_loading: optional boolean`

                      If true, tool will not be included in initial system prompt. Only loaded when returned via tool_reference from tool search.

                    - `input_examples: optional array of map[unknown]`

                    - `max_characters: optional number or null`

                      Maximum number of characters to display when viewing a file. If not specified, defaults to displaying the full file.

                      minimum: 1

                    - `strict: optional boolean`

                      When true, guarantees schema validation on tool names and inputs

                  - `BetaWebSearchTool20250305 object`

                    - `type: "web_search_20250305"`

                    - `name: "web_search"`

                      Name of the tool.

                      This is how the tool will be called by the model and in `tool_use` blocks.

                    - `allowed_callers: optional array of "direct" or "code_execution_20250825" or "code_execution_20260120" or "code_execution_20260521"`

                      - `"direct"`

                      - `"code_execution_20250825"`

                      - `"code_execution_20260120"`

                      - `"code_execution_20260521"`

                    - `allowed_domains: optional array of string or null`

                      If provided, only these domains will be included in results. Cannot be used alongside `blocked_domains`.

                    - `blocked_domains: optional array of string or null`

                      If provided, these domains will never appear in results. Cannot be used alongside `allowed_domains`.

                    - `cache_control: optional BetaCacheControlEphemeral or null`

                      Create a cache control breakpoint at this content block.

                    - `defer_loading: optional boolean`

                      If true, tool will not be included in initial system prompt. Only loaded when returned via tool_reference from tool search.

                    - `max_uses: optional number or null`

                      Maximum number of times the tool can be used in the API request.

                      minimum: 1

                    - `strict: optional boolean`

                      When true, guarantees schema validation on tool names and inputs

                    - `user_location: optional BetaUserLocation or null`

                      Parameters for the user's location. Used to provide more relevant search results.

                      - `type: "approximate"`

                      - `city: optional string or null`

                        The city of the user.

                        minLength: 1, maxLength: 255

                      - `country: optional string or null`

                        The two letter [ISO country code](https://en.wikipedia.org/wiki/ISO_3166-1_alpha-2) of the user.

                        minLength: 2, maxLength: 2

                      - `region: optional string or null`

                        The region of the user.

                        minLength: 1, maxLength: 255

                      - `timezone: optional string or null`

                        The [IANA timezone](https://nodatime.org/TimeZones) of the user.

                        minLength: 1, maxLength: 255

                  - `BetaWebFetchTool20250910 object`

                    - `type: "web_fetch_20250910"`

                    - `name: "web_fetch"`

                      Name of the tool.

                      This is how the tool will be called by the model and in `tool_use` blocks.

                    - `allowed_callers: optional array of "direct" or "code_execution_20250825" or "code_execution_20260120" or "code_execution_20260521"`

                      - `"direct"`

                      - `"code_execution_20250825"`

                      - `"code_execution_20260120"`

                      - `"code_execution_20260521"`

                    - `allowed_domains: optional array of string or null`

                      List of domains to allow fetching from

                    - `blocked_domains: optional array of string or null`

                      List of domains to block fetching from

                    - `cache_control: optional BetaCacheControlEphemeral or null`

                      Create a cache control breakpoint at this content block.

                    - `citations: optional BetaCitationsConfigParam or null`

                      Citations configuration for fetched documents. Citations are disabled by default.

                    - `defer_loading: optional boolean`

                      If true, tool will not be included in initial system prompt. Only loaded when returned via tool_reference from tool search.

                    - `max_content_tokens: optional number or null`

                      Maximum number of tokens used by including web page text content in the context. The limit is approximate and does not apply to binary content such as PDFs.

                      minimum: 1

                    - `max_uses: optional number or null`

                      Maximum number of times the tool can be used in the API request.

                      minimum: 1

                    - `strict: optional boolean`

                      When true, guarantees schema validation on tool names and inputs

                    - `url_sources: optional BetaWebFetchURLSources or null`

                      Which sources contribute to the set of URLs the tool may fetch. Omitted means every source.

                      - `client_tool_results: optional BetaWebFetchURLSourceAll or BetaWebFetchURLSourceNone or BetaWebFetchURLSourceOnly or BetaWebFetchURLSourceExcept`

                        Which client tools' results contribute fetchable URLs: "all", "none", or an only or except list of client tool names from tools[].

                        - `BetaWebFetchURLSourceAll object`

                          The `url_sources` variant under which a source contributes in
                          full: every result of the tool filter's source, or all user input.

                          - `type: "all"`

                        - `BetaWebFetchURLSourceNone object`

                          The `url_sources` variant under which a source contributes nothing:
                          no result of the tool filter's source, or no user input.

                          - `type: "none"`

                        - `BetaWebFetchURLSourceOnly object`

                          The tool filter variant under which only the named tools' results
                          contribute.

                          - `type: "only"`

                          - `tools: array of BetaWebFetchURLSourceToolReference`

                            - `type: "tool_reference"`

                            - `name: string`

                        - `BetaWebFetchURLSourceExcept object`

                          The tool filter variant under which every result but the named
                          tools' contributes.

                          - `type: "except"`

                          - `tools: array of BetaWebFetchURLSourceToolReference`

                            - `type: "tool_reference"`

                            - `name: string`

                      - `server_tool_results: optional BetaWebFetchURLSourceAll or BetaWebFetchURLSourceNone or BetaWebFetchURLSourceOnly or BetaWebFetchURLSourceExcept`

                        Which server tools' results contribute fetchable URLs: "all", "none", or an only or except list of server tool names from tools[]; only web_search and web_fetch results ever contribute.

                        - `BetaWebFetchURLSourceAll object`

                          The `url_sources` variant under which a source contributes in
                          full: every result of the tool filter's source, or all user input.

                        - `BetaWebFetchURLSourceNone object`

                          The `url_sources` variant under which a source contributes nothing:
                          no result of the tool filter's source, or no user input.

                        - `BetaWebFetchURLSourceOnly object`

                          The tool filter variant under which only the named tools' results
                          contribute.

                        - `BetaWebFetchURLSourceExcept object`

                          The tool filter variant under which every result but the named
                          tools' contributes.

                      - `user_input: optional BetaWebFetchURLSourceAll or BetaWebFetchURLSourceNone`

                        Whether URLs in user messages are fetchable: "all" or "none".

                        - `BetaWebFetchURLSourceAll object`

                          The `url_sources` variant under which a source contributes in
                          full: every result of the tool filter's source, or all user input.

                        - `BetaWebFetchURLSourceNone object`

                          The `url_sources` variant under which a source contributes nothing:
                          no result of the tool filter's source, or no user input.

                  - `BetaWebSearchTool20260209 object`

                    - `type: "web_search_20260209"`

                    - `name: "web_search"`

                      Name of the tool.

                      This is how the tool will be called by the model and in `tool_use` blocks.

                    - `allowed_callers: optional array of "direct" or "code_execution_20250825" or "code_execution_20260120" or "code_execution_20260521"`

                      - `"direct"`

                      - `"code_execution_20250825"`

                      - `"code_execution_20260120"`

                      - `"code_execution_20260521"`

                    - `allowed_domains: optional array of string or null`

                      If provided, only these domains will be included in results. Cannot be used alongside `blocked_domains`.

                    - `blocked_domains: optional array of string or null`

                      If provided, these domains will never appear in results. Cannot be used alongside `allowed_domains`.

                    - `cache_control: optional BetaCacheControlEphemeral or null`

                      Create a cache control breakpoint at this content block.

                    - `defer_loading: optional boolean`

                      If true, tool will not be included in initial system prompt. Only loaded when returned via tool_reference from tool search.

                    - `max_uses: optional number or null`

                      Maximum number of times the tool can be used in the API request.

                      minimum: 1

                    - `strict: optional boolean`

                      When true, guarantees schema validation on tool names and inputs

                    - `user_location: optional BetaUserLocation or null`

                      Parameters for the user's location. Used to provide more relevant search results.

                  - `BetaWebFetchTool20260209 object`

                    - `type: "web_fetch_20260209"`

                    - `name: "web_fetch"`

                      Name of the tool.

                      This is how the tool will be called by the model and in `tool_use` blocks.

                    - `allowed_callers: optional array of "direct" or "code_execution_20250825" or "code_execution_20260120" or "code_execution_20260521"`

                      - `"direct"`

                      - `"code_execution_20250825"`

                      - `"code_execution_20260120"`

                      - `"code_execution_20260521"`

                    - `allowed_domains: optional array of string or null`

                      List of domains to allow fetching from

                    - `blocked_domains: optional array of string or null`

                      List of domains to block fetching from

                    - `cache_control: optional BetaCacheControlEphemeral or null`

                      Create a cache control breakpoint at this content block.

                    - `citations: optional BetaCitationsConfigParam or null`

                      Citations configuration for fetched documents. Citations are disabled by default.

                    - `defer_loading: optional boolean`

                      If true, tool will not be included in initial system prompt. Only loaded when returned via tool_reference from tool search.

                    - `max_content_tokens: optional number or null`

                      Maximum number of tokens used by including web page text content in the context. The limit is approximate and does not apply to binary content such as PDFs.

                      minimum: 1

                    - `max_uses: optional number or null`

                      Maximum number of times the tool can be used in the API request.

                      minimum: 1

                    - `strict: optional boolean`

                      When true, guarantees schema validation on tool names and inputs

                    - `url_sources: optional BetaWebFetchURLSources or null`

                      Which sources contribute to the set of URLs the tool may fetch. Omitted means every source.

                  - `BetaWebFetchTool20260309 object`

                    Web fetch tool with use_cache parameter for bypassing cached content.

                    - `type: "web_fetch_20260309"`

                    - `name: "web_fetch"`

                      Name of the tool.

                      This is how the tool will be called by the model and in `tool_use` blocks.

                    - `allowed_callers: optional array of "direct" or "code_execution_20250825" or "code_execution_20260120" or "code_execution_20260521"`

                      - `"direct"`

                      - `"code_execution_20250825"`

                      - `"code_execution_20260120"`

                      - `"code_execution_20260521"`

                    - `allowed_domains: optional array of string or null`

                      List of domains to allow fetching from

                    - `blocked_domains: optional array of string or null`

                      List of domains to block fetching from

                    - `cache_control: optional BetaCacheControlEphemeral or null`

                      Create a cache control breakpoint at this content block.

                    - `citations: optional BetaCitationsConfigParam or null`

                      Citations configuration for fetched documents. Citations are disabled by default.

                    - `defer_loading: optional boolean`

                      If true, tool will not be included in initial system prompt. Only loaded when returned via tool_reference from tool search.

                    - `max_content_tokens: optional number or null`

                      Maximum number of tokens used by including web page text content in the context. The limit is approximate and does not apply to binary content such as PDFs.

                      minimum: 1

                    - `max_uses: optional number or null`

                      Maximum number of times the tool can be used in the API request.

                      minimum: 1

                    - `strict: optional boolean`

                      When true, guarantees schema validation on tool names and inputs

                    - `url_sources: optional BetaWebFetchURLSources or null`

                      Which sources contribute to the set of URLs the tool may fetch. Omitted means every source.

                    - `use_cache: optional boolean`

                      Whether to use cached content. Set to false to bypass the cache and fetch fresh content. Only set to false when the user explicitly requests fresh content or when fetching rapidly-changing sources.

                  - `BetaWebSearchTool20260318 object`

                    - `type: "web_search_20260318"`

                    - `name: "web_search"`

                      Name of the tool.

                      This is how the tool will be called by the model and in `tool_use` blocks.

                    - `allowed_callers: optional array of "direct" or "code_execution_20250825" or "code_execution_20260120" or "code_execution_20260521"`

                      - `"direct"`

                      - `"code_execution_20250825"`

                      - `"code_execution_20260120"`

                      - `"code_execution_20260521"`

                    - `allowed_domains: optional array of string or null`

                      If provided, only these domains will be included in results. Cannot be used alongside `blocked_domains`.

                    - `blocked_domains: optional array of string or null`

                      If provided, these domains will never appear in results. Cannot be used alongside `allowed_domains`.

                    - `cache_control: optional BetaCacheControlEphemeral or null`

                      Create a cache control breakpoint at this content block.

                    - `defer_loading: optional boolean`

                      If true, tool will not be included in initial system prompt. Only loaded when returned via tool_reference from tool search.

                    - `max_uses: optional number or null`

                      Maximum number of times the tool can be used in the API request.

                      minimum: 1

                    - `response_inclusion: optional "full" or "excluded"`

                      How this tool's result blocks appear in the API response when the result was consumed by a completed code_execution call in the same turn. 'full' returns the complete content (default). 'excluded' drops the nested server_tool_use and result block pair entirely. Results from direct calls, or from code_execution calls that paused before completing, are always returned in full so they can be sent back on the next turn.

                      - `"full"`

                      - `"excluded"`

                    - `strict: optional boolean`

                      When true, guarantees schema validation on tool names and inputs

                    - `user_location: optional BetaUserLocation or null`

                      Parameters for the user's location. Used to provide more relevant search results.

                  - `BetaWebFetchTool20260318 object`

                    - `type: "web_fetch_20260318"`

                    - `name: "web_fetch"`

                      Name of the tool.

                      This is how the tool will be called by the model and in `tool_use` blocks.

                    - `allowed_callers: optional array of "direct" or "code_execution_20250825" or "code_execution_20260120" or "code_execution_20260521"`

                      - `"direct"`

                      - `"code_execution_20250825"`

                      - `"code_execution_20260120"`

                      - `"code_execution_20260521"`

                    - `allowed_domains: optional array of string or null`

                      List of domains to allow fetching from

                    - `blocked_domains: optional array of string or null`

                      List of domains to block fetching from

                    - `cache_control: optional BetaCacheControlEphemeral or null`

                      Create a cache control breakpoint at this content block.

                    - `citations: optional BetaCitationsConfigParam or null`

                      Citations configuration for fetched documents. Citations are disabled by default.

                    - `defer_loading: optional boolean`

                      If true, tool will not be included in initial system prompt. Only loaded when returned via tool_reference from tool search.

                    - `max_content_tokens: optional number or null`

                      Maximum number of tokens used by including web page text content in the context. The limit is approximate and does not apply to binary content such as PDFs.

                      minimum: 1

                    - `max_uses: optional number or null`

                      Maximum number of times the tool can be used in the API request.

                      minimum: 1

                    - `response_inclusion: optional "full" or "excluded"`

                      How this tool's result blocks appear in the API response when the result was consumed by a completed code_execution call in the same turn. 'full' returns the complete content (default). 'excluded' drops the nested server_tool_use and result block pair entirely. Results from direct calls, or from code_execution calls that paused before completing, are always returned in full so they can be sent back on the next turn.

                      - `"full"`

                      - `"excluded"`

                    - `strict: optional boolean`

                      When true, guarantees schema validation on tool names and inputs

                    - `url_sources: optional BetaWebFetchURLSources or null`

                      Which sources contribute to the set of URLs the tool may fetch. Omitted means every source.

                    - `use_cache: optional boolean`

                      Whether to use cached content. Set to false to bypass the cache and fetch fresh content. Only set to false when the user explicitly requests fresh content or when fetching rapidly-changing sources.

                  - `BetaAdvisorTool20260301 object`

                    - `type: "advisor_20260301"`

                    - `model: Model`

                      The model that will complete your prompt.

                      See [models](https://docs.anthropic.com/en/docs/models-overview) for additional details and options.

                      - `"claude-opus-5-6"`

                        Powerful intelligence for coding, knowledge work, and long-running agents

                      - `"claude-sonnet-5-6"`

                        Efficient model for coding and agents

                      - `"claude-fable-5-2"`

                        Built for the most ambitious work in coding, enterprise workflows, and the sciences

                      - `"claude-mythos-5-2"`

                        Built for the most demanding cybersecurity and life sciences research, available through verification programs

                      - `"claude-haiku-5-5"`

                        Fastest model for high-volume, real-time tasks

                      - `"claude-sonnet-5-5"`

                        Efficient model for coding and agents

                      - `"claude-fable-5-1"`

                        Frontier intelligence for ambitious tasks across coding, scientific discovery, and enterprise workflows

                      - `"claude-opus-5-5"`

                        Powerful intelligence for coding, knowledge work, and long-running agents

                      - `"claude-mythos-5-1"`

                        Our most capable model for cybersecurity and biology research, available through trusted access programs

                      - `"claude-sonnet-5"`

                        Efficient model for coding and agents

                      - `"claude-fable-5"`

                        Next generation of intelligence for the hardest knowledge work and coding problems

                      - `"claude-mythos-5"`

                        Most capable model for cybersecurity and biology research

                      - `"claude-opus-5"`

                        Powerful intelligence for long-running agents and coding

                      - `"claude-opus-4-8"`

                        Powerful intelligence for long-running agents and coding

                      - `"claude-opus-4-7"`

                        Powerful intelligence for long-running agents and coding

                      - `"claude-opus-4-6"`

                        Powerful intelligence for long-running agents and coding

                      - `"claude-sonnet-4-6"`

                        Best combination of speed and intelligence

                      - `"claude-haiku-4-5"`

                      - `"claude-haiku-4-5-20251001"`

                      - `"claude-opus-4-5"`

                        **Deprecated**: Will reach end-of-life on January 22, 2027. Please migrate to claude-opus-5-5. Visit https://docs.anthropic.com/en/docs/resources/model-deprecations for more information.

                        Powerful intelligence for long-running agents and coding

                      - `"claude-opus-4-5-20251101"`

                        **Deprecated**: Will reach end-of-life on January 22, 2027. Please migrate to claude-opus-5-5. Visit https://docs.anthropic.com/en/docs/resources/model-deprecations for more information.

                        Powerful intelligence for long-running agents and coding

                      - `string`

                    - `name: "advisor"`

                      Name of the tool.

                      This is how the tool will be called by the model and in `tool_use` blocks.

                    - `allowed_callers: optional array of "direct" or "code_execution_20250825" or "code_execution_20260120" or "code_execution_20260521"`

                      - `"direct"`

                      - `"code_execution_20250825"`

                      - `"code_execution_20260120"`

                      - `"code_execution_20260521"`

                    - `cache_control: optional BetaCacheControlEphemeral or null`

                      Create a cache control breakpoint at this content block.

                    - `caching: optional BetaCacheControlEphemeral or null`

                      Caching for the advisor's own prompt. When set, each advisor call writes a cache entry at the given TTL so subsequent calls in the same conversation read the stable prefix. When omitted, the advisor prompt is not cached.

                    - `defer_loading: optional boolean`

                      If true, tool will not be included in initial system prompt. Only loaded when returned via tool_reference from tool search.

                    - `max_tokens: optional number or null`

                      Bounds the advisor's total output (thinking + text) per call. When the advisor hits this cap, the returned advisor_result or advisor_redacted_result block carries stop_reason='max_tokens', and a truncation note is appended to the advice text the worker model sees (inside the encrypted blob in redacted mode). When set, the API also passes the advisor its remaining-token budget, so the advisor shapes its output toward the cap. When omitted, the advisor model's default output cap applies and the API doesn't pass a budget.

                      minimum: 1024

                    - `max_uses: optional number or null`

                      Maximum number of times the tool can be used in the API request.

                      minimum: 1

                    - `strict: optional boolean`

                      When true, guarantees schema validation on tool names and inputs

                  - `BetaToolSearchToolBM25_20251119 object`

                    - `type: "tool_search_tool_bm25_20251119" or "tool_search_tool_bm25"`

                      - `"tool_search_tool_bm25_20251119"`

                      - `"tool_search_tool_bm25"`

                    - `name: "tool_search_tool_bm25"`

                      Name of the tool.

                      This is how the tool will be called by the model and in `tool_use` blocks.

                    - `allowed_callers: optional array of "direct" or "code_execution_20250825" or "code_execution_20260120" or "code_execution_20260521"`

                      - `"direct"`

                      - `"code_execution_20250825"`

                      - `"code_execution_20260120"`

                      - `"code_execution_20260521"`

                    - `cache_control: optional BetaCacheControlEphemeral or null`

                      Create a cache control breakpoint at this content block.

                    - `defer_loading: optional boolean`

                      If true, tool will not be included in initial system prompt. Only loaded when returned via tool_reference from tool search.

                    - `strict: optional boolean`

                      When true, guarantees schema validation on tool names and inputs

                  - `BetaToolSearchToolRegex20251119 object`

                    - `type: "tool_search_tool_regex_20251119" or "tool_search_tool_regex"`

                      - `"tool_search_tool_regex_20251119"`

                      - `"tool_search_tool_regex"`

                    - `name: "tool_search_tool_regex"`

                      Name of the tool.

                      This is how the tool will be called by the model and in `tool_use` blocks.

                    - `allowed_callers: optional array of "direct" or "code_execution_20250825" or "code_execution_20260120" or "code_execution_20260521"`

                      - `"direct"`

                      - `"code_execution_20250825"`

                      - `"code_execution_20260120"`

                      - `"code_execution_20260521"`

                    - `cache_control: optional BetaCacheControlEphemeral or null`

                      Create a cache control breakpoint at this content block.

                    - `defer_loading: optional boolean`

                      If true, tool will not be included in initial system prompt. Only loaded when returned via tool_reference from tool search.

                    - `strict: optional boolean`

                      When true, guarantees schema validation on tool names and inputs

                  - `BetaMCPToolset object`

                    Configuration for a group of tools from an MCP server.

                    Allows configuring enabled status and defer_loading for all tools
                    from an MCP server, with optional per-tool overrides.

                    - `type: "mcp_toolset"`

                    - `mcp_server_name: string`

                      Name of the MCP server to configure tools for

                      minLength: 1, maxLength: 255

                    - `cache_control: optional BetaCacheControlEphemeral or null`

                      Create a cache control breakpoint at this content block.

                    - `configs: optional map[BetaMCPToolConfig] or null`

                      Configuration overrides for specific tools, keyed by tool name

                      - `defer_loading: optional boolean`

                      - `enabled: optional boolean`

                    - `default_config: optional BetaMCPToolDefaultConfig`

                      Default configuration applied to all tools from this server

                      - `defer_loading: optional boolean`

                      - `enabled: optional boolean`

                    - `tools: optional array of BetaMCPToolParam or null`

                      The server's tool listing, pinned: when present, the server is not asked for its tools before sampling and exactly these entries, with `default_config` and `configs` applied, are the toolset's tools. Copy it from the `mcp_tool_listing` block of an earlier response.

                      - `input_schema: map[unknown]`

                        The tool's input schema as the MCP server lists it, verbatim.

                      - `name: string`

                        The tool's name as the MCP server lists it (not prefixed with the server name).

                        minLength: 1

                      - `description: optional string or null`

                        The tool's description as the MCP server lists it.

                  - `BetaWaitTool20261101 object`

                    The tool that the model calls when it has nothing to do until a running
                    tool call has a result.

                    Declare it from the first request of a conversation, so that `tools` does not
                    change midway. A request must declare it once `messages` holds a `tool_result`
                    whose `status` is `running`, or a later result for the same call.

                    The API does not wait. After a `wait` call, send your next request when a
                    result is ready, or when any `timeout_seconds` in the `wait` call's input or
                    your `max_wait_seconds` has passed. In that request, answer the `wait` call
                    with a `tool_result` of its own, and send each ready result as a `tool_result`
                    with the `tool_use_id` of the call that it belongs to.

                    - `type: "wait_20261101"`

                    - `name: "wait"`

                      Name of the tool.

                      This is how the tool will be called by the model and in `tool_use` blocks.

                    - `cache_control: optional BetaCacheControlEphemeral or null`

                      Create a cache control breakpoint at this content block.

                    - `max_wait_seconds: optional number`

                      The longest that one wait may last, in seconds. The model is told this limit. The API does not enforce it, so your code must end the wait.

                      minimum: 1, maximum: 86400

            - `cache_control: optional BetaCacheControlEphemeral or null`

              Create a cache control breakpoint at this content block.

          - `BetaRequestToolRemovalBlock object`

            Mid-conversation directive to withdraw a tool.

            `tool` references a tool (or MCP toolset) by name: one declared in the
            request's `tools` or defined earlier in `messages`. It is no longer
            offered to the model from this point in the conversation onward.

            - `type: "tool_removal"`

            - `tool: BetaToolChangeToolReference or BetaToolChangeMCPToolReference or BetaToolChangeMCPToolsetReference`

              - `BetaToolChangeToolReference object`

                Reference to a single tool, by the name the model uses to call it: a
                tool declared in `tools` or defined by an earlier `tool_addition`
                block. Does not accept the composed `{server}_{name}` form the server
                assigns to MCP-resolved tools; use `mcp_tool_reference` or
                `mcp_toolset_reference` for those.

              - `BetaToolChangeMCPToolReference object`

                Reference to a single MCP tool by its server and remote name; the
                same `server_name`/`name` pair `mcp_tool_use` carries.

              - `BetaToolChangeMCPToolsetReference object`

                Reference to every tool in the named MCP server's toolset.

            - `cache_control: optional BetaCacheControlEphemeral or null`

              Create a cache control breakpoint at this content block.

      - `BetaRequestToolAdditionBlock object`

        Mid-conversation directive to make a tool available.

        `tool` is a reference to a tool (or MCP toolset) declared in the
        request's `tools`. Under the `inline-tools-2026-09-15` beta it may
        instead be a reference to a tool defined earlier in `messages`, or a
        `tool_definition` object that carries an inline tool definition in
        `definition` (the same object a `tools` entry holds). An `mcp_toolset`
        definition also requires `mcp-client-2026-09-15` or a later MCP beta. The tool is
        offered to the model from this point in the conversation onward.

      - `BetaRequestToolRemovalBlock object`

        Mid-conversation directive to withdraw a tool.

        `tool` references a tool (or MCP toolset) by name: one declared in the
        request's `tools` or defined earlier in `messages`. It is no longer
        offered to the model from this point in the conversation onward.

      - `BetaMCPToolListingBlockParam object`

        The tool listing an MCP server returned while an earlier response was
        produced, as that response carried it. Send the assistant message back
        unchanged, this block included, and the server uses this listing for the
        matching `mcp_toolset` instead of asking the MCP server again.

        - `type: "mcp_tool_listing"`

        - `mcp_server_name: string`

          The name of the MCP server this listing came from, as `mcp_servers` declares it.

          minLength: 1, maxLength: 255

        - `tools: array of BetaMCPToolParam`

          The server's tools, exactly as the response listed them.

          - `input_schema: map[unknown]`

            The tool's input schema as the MCP server lists it, verbatim.

          - `name: string`

            The tool's name as the MCP server lists it (not prefixed with the server name).

            minLength: 1

          - `description: optional string or null`

            The tool's description as the MCP server lists it.

      - `BetaFallbackBlockParam object`

        A `fallback` block echoed back from a prior response.

        Accepted in `messages[].content` and not rendered into the prompt; not
        validated against the request's `fallbacks` chain or top-level `model`.

        When you send the assistant turn back, keep this block in its
        original position. The block marks the boundary between content produced
        before and after a fallback hop, and the server relies on that boundary
        to validate the turn: when thinking runs flank the boundary, omitting
        the block merges them into one span the server cannot validate (the
        request is rejected), and moving it into the middle of a single run is
        likewise rejected; between non-thinking blocks the block's placement has
        no effect on thinking validation.

        Some blocks from before the turn's final `fallback` block must be left
        out when you send the turn back, and no `tool_result` is sent for a
        `tool_use` block you left out.

        See the [refusals and fallback guide](https://platform.claude.com/docs/en/build-with-claude/refusals-and-fallback?sdk=http#continuing-the-conversation) to learn which blocks to keep.

        - `type: "fallback"`

        - `from: BetaFallbackInfoParam`

          Identifies one hop of a fallback transition.

          - `model: Model`

            The model that will complete your prompt.

            See [models](https://docs.anthropic.com/en/docs/models-overview) for additional details and options.

        - `to: BetaFallbackInfoParam`

          Identifies one hop of a fallback transition.

        - `trigger: optional unknown`

          The response block's `trigger`, echoed verbatim. Accepted and ignored by the server; any object or `null` is allowed.

  - `role: "assistant"`

### Beta Base64 Image Source

- `BetaBase64ImageSource object`

  - `type: "base64"`

  - `data: string`

    format: byte

  - `media_type: "image/jpeg" or "image/png" or "image/gif" or "image/webp"`

    - `"image/jpeg"`

    - `"image/png"`

    - `"image/gif"`

    - `"image/webp"`

### Beta Base64 PDF Source

- `BetaBase64PDFSource object`

  - `type: "base64"`

  - `data: string`

    format: byte

  - `media_type: "application/pdf"`

### Beta Bash Code Execution Output Block

- `BetaBashCodeExecutionOutputBlock object`

  - `type: "bash_code_execution_output"`

    default: bash_code_execution_output

  - `file_id: string`

### Beta Bash Code Execution Output Block Param

- `BetaBashCodeExecutionOutputBlockParam object`

  - `type: "bash_code_execution_output"`

  - `file_id: string`

### Beta Bash Code Execution Result Block

- `BetaBashCodeExecutionResultBlock object`

  - `type: "bash_code_execution_result"`

    default: bash_code_execution_result

  - `content: array of BetaBashCodeExecutionOutputBlock`

    - `type: "bash_code_execution_output"`

      default: bash_code_execution_output

    - `file_id: string`

  - `return_code: number`

  - `stderr: string`

  - `stdout: string`

### Beta Bash Code Execution Result Block Param

- `BetaBashCodeExecutionResultBlockParam object`

  - `type: "bash_code_execution_result"`

  - `content: array of BetaBashCodeExecutionOutputBlockParam`

    - `type: "bash_code_execution_output"`

    - `file_id: string`

  - `return_code: number`

  - `stderr: string`

  - `stdout: string`

### Beta Bash Code Execution Tool Result Block

- `BetaBashCodeExecutionToolResultBlock object`

  - `type: "bash_code_execution_tool_result"`

    default: bash_code_execution_tool_result

  - `content: BetaBashCodeExecutionToolResultErrorObject or BetaBashCodeExecutionResultBlock`

    - `BetaBashCodeExecutionToolResultErrorObject object`

      - `type: "bash_code_execution_tool_result_error"`

        default: bash_code_execution_tool_result_error

      - `error_code: "invalid_tool_input" or "unavailable" or "too_many_requests" or 2 more`

        - `"invalid_tool_input"`

        - `"unavailable"`

        - `"too_many_requests"`

        - `"execution_time_exceeded"`

        - `"output_file_too_large"`

    - `BetaBashCodeExecutionResultBlock object`

      - `type: "bash_code_execution_result"`

        default: bash_code_execution_result

      - `content: array of BetaBashCodeExecutionOutputBlock`

        - `type: "bash_code_execution_output"`

          default: bash_code_execution_output

        - `file_id: string`

      - `return_code: number`

      - `stderr: string`

      - `stdout: string`

  - `tool_use_id: string`

    pattern: ^srvtoolu_[a-zA-Z0-9_]+$

### Beta Bash Code Execution Tool Result Block Param

- `BetaBashCodeExecutionToolResultBlockParam object`

  - `type: "bash_code_execution_tool_result"`

  - `content: BetaBashCodeExecutionToolResultErrorParam or BetaBashCodeExecutionResultBlockParam`

    - `BetaBashCodeExecutionToolResultErrorParam object`

      - `type: "bash_code_execution_tool_result_error"`

      - `error_code: "invalid_tool_input" or "unavailable" or "too_many_requests" or 2 more`

        - `"invalid_tool_input"`

        - `"unavailable"`

        - `"too_many_requests"`

        - `"execution_time_exceeded"`

        - `"output_file_too_large"`

    - `BetaBashCodeExecutionResultBlockParam object`

      - `type: "bash_code_execution_result"`

      - `content: array of BetaBashCodeExecutionOutputBlockParam`

        - `type: "bash_code_execution_output"`

        - `file_id: string`

      - `return_code: number`

      - `stderr: string`

      - `stdout: string`

  - `tool_use_id: string`

    pattern: ^srvtoolu_[a-zA-Z0-9_]+$

  - `cache_control: optional BetaCacheControlEphemeral or null`

    Create a cache control breakpoint at this content block.

    - `type: "ephemeral"`

    - `ttl: optional "5m" or "1h"`

      The time-to-live for the cache control breakpoint.

      This may be one the following values:

      - `5m`: 5 minutes
      - `1h`: 1 hour

      Defaults to `5m`. See [prompt caching pricing](https://platform.claude.com/docs/en/build-with-claude/prompt-caching?sdk=http) for details.

      - `"5m"`

      - `"1h"`

### Beta Bash Code Execution Tool Result Error Object

- `BetaBashCodeExecutionToolResultErrorObject object`

  - `type: "bash_code_execution_tool_result_error"`

    default: bash_code_execution_tool_result_error

  - `error_code: "invalid_tool_input" or "unavailable" or "too_many_requests" or 2 more`

    - `"invalid_tool_input"`

    - `"unavailable"`

    - `"too_many_requests"`

    - `"execution_time_exceeded"`

    - `"output_file_too_large"`

### Beta Bash Code Execution Tool Result Error Param

- `BetaBashCodeExecutionToolResultErrorParam object`

  - `type: "bash_code_execution_tool_result_error"`

  - `error_code: "invalid_tool_input" or "unavailable" or "too_many_requests" or 2 more`

    - `"invalid_tool_input"`

    - `"unavailable"`

    - `"too_many_requests"`

    - `"execution_time_exceeded"`

    - `"output_file_too_large"`

### Beta Bill To

- `BetaBillTo = "self" or "user_profile"`

  Who is billed for a request.

  - `"self"`

  - `"user_profile"`

### Beta Billing Policy

- `BetaBillingPolicy object`

  Declares which organization is billed for the request.

  - `type: "billing_policy"`

  - `bill_to: optional BetaBillTo`

    Who is billed. `self`, the default, bills your organization, as if `billing_policy` were omitted. `user_profile` bills the customer behind the user profile the request names; if that customer has not linked an Anthropic organization to the profile, or has not allowed your organization to bill it, the request is rejected rather than billed to you.

    - `"self"`

    - `"user_profile"`

### Beta Browser Click Target

- `BetaBrowserClickTarget = BetaBrowserCoordinateTarget or BetaBrowserRefTarget`

  Where to act: either a viewport coordinate or an element reference.

  - `BetaBrowserCoordinateTarget object`

    A point in the browser viewport, in viewport pixels (the same frame as a
    full-viewport screenshot).

    - `type: "coordinate"`

    - `x: number`

      Pixels from the left edge of the viewport.

      minimum: 0

    - `y: number`

      Pixels from the top edge of the viewport.

      minimum: 0

  - `BetaBrowserRefTarget object`

    An element on the page, identified by a reference from a prior `read_page` or
    `find` result. References are scoped to the tab that produced them and become
    stale after navigation or a major re-render.

    - `type: "ref"`

    - `ref: string`

      An element reference (e.g. "ref_7") returned by a prior `read_page` or `find` result.

### Beta Browser Close Tab Config

- `BetaBrowserCloseTabConfig object`

  `close_tab`'s config overrides.

  - `defer_loading: optional boolean or null`

    Defer loading for this member. Must resolve to the same value on every enabled member of the toolset.

  - `enabled: optional boolean or null`

    Whether this member is offered to the model. Default is per member, per the toolset's documentation. A member whose enabled resolves false is withheld from the served schema.

### Beta Browser Close Tab Input

- `BetaBrowserCloseTabInput object`

  Close the tab with the given tab_id.

  - `tab_id: string`

    The tab to close.

### Beta Browser Close Tab Tool Use Block

- `BetaBrowserCloseTabToolUseBlock object`

  - `type: "tool_use"`

    default: tool_use

  - `id: string`

    pattern: ^[a-zA-Z0-9_-]+$

  - `input: BetaBrowserCloseTabInput`

    Close the tab with the given tab_id.

    - `tab_id: string`

      The tab to close.

  - `name: "close_tab"`

  - `toolset_name: "browser"`

  - `caller: optional BetaToolUseCaller`

    Which party invoked the tool call: the model directly, or a server tool on its behalf.

    - `BetaDirectCaller object`

      Tool invocation directly from the model.

      - `type: "direct"`

    - `BetaServerToolCaller object`

      Tool invocation generated by a server-side tool.

      - `type: "code_execution_20250825"`

      - `tool_id: string`

        pattern: ^srvtoolu_[a-zA-Z0-9_]+$

    - `BetaServerToolCaller20260120 object`

      - `type: "code_execution_20260120"`

      - `tool_id: string`

        pattern: ^srvtoolu_[a-zA-Z0-9_]+$

### Beta Browser Coordinate Target

- `BetaBrowserCoordinateTarget object`

  A point in the browser viewport, in viewport pixels (the same frame as a
  full-viewport screenshot).

  - `type: "coordinate"`

  - `x: number`

    Pixels from the left edge of the viewport.

    minimum: 0

  - `y: number`

    Pixels from the top edge of the viewport.

    minimum: 0

### Beta Browser Double Click Config

- `BetaBrowserDoubleClickConfig object`

  `double_click`'s config overrides.

  - `defer_loading: optional boolean or null`

    Defer loading for this member. Must resolve to the same value on every enabled member of the toolset.

  - `enabled: optional boolean or null`

    Whether this member is offered to the model. Default is per member, per the toolset's documentation. A member whose enabled resolves false is withheld from the served schema.

### Beta Browser Double Click Input

- `BetaBrowserDoubleClickInput object`

  Double left-click at a viewport coordinate or on an element by reference.

  - `target: BetaBrowserClickTarget`

    Where to act: either a viewport coordinate or an element reference.

    - `BetaBrowserCoordinateTarget object`

      A point in the browser viewport, in viewport pixels (the same frame as a
      full-viewport screenshot).

      - `type: "coordinate"`

      - `x: number`

        Pixels from the left edge of the viewport.

        minimum: 0

      - `y: number`

        Pixels from the top edge of the viewport.

        minimum: 0

    - `BetaBrowserRefTarget object`

      An element on the page, identified by a reference from a prior `read_page` or
      `find` result. References are scoped to the tab that produced them and become
      stale after navigation or a major re-render.

      - `type: "ref"`

      - `ref: string`

        An element reference (e.g. "ref_7") returned by a prior `read_page` or `find` result.

  - `modifiers: optional string or null`

    Optional modifier key chord to hold for the duration of this action (e.g. "shift", "ctrl+shift", "cmd+alt").

  - `tab_id: optional string or null`

    Tab to act on. Defaults to the active tab when omitted.

### Beta Browser Double Click Tool Use Block

- `BetaBrowserDoubleClickToolUseBlock object`

  - `type: "tool_use"`

    default: tool_use

  - `id: string`

    pattern: ^[a-zA-Z0-9_-]+$

  - `input: BetaBrowserDoubleClickInput`

    Double left-click at a viewport coordinate or on an element by reference.

    - `target: BetaBrowserClickTarget`

      Where to act: either a viewport coordinate or an element reference.

      - `BetaBrowserCoordinateTarget object`

        A point in the browser viewport, in viewport pixels (the same frame as a
        full-viewport screenshot).

        - `type: "coordinate"`

        - `x: number`

          Pixels from the left edge of the viewport.

          minimum: 0

        - `y: number`

          Pixels from the top edge of the viewport.

          minimum: 0

      - `BetaBrowserRefTarget object`

        An element on the page, identified by a reference from a prior `read_page` or
        `find` result. References are scoped to the tab that produced them and become
        stale after navigation or a major re-render.

        - `type: "ref"`

        - `ref: string`

          An element reference (e.g. "ref_7") returned by a prior `read_page` or `find` result.

    - `modifiers: optional string or null`

      Optional modifier key chord to hold for the duration of this action (e.g. "shift", "ctrl+shift", "cmd+alt").

    - `tab_id: optional string or null`

      Tab to act on. Defaults to the active tab when omitted.

  - `name: "double_click"`

  - `toolset_name: "browser"`

  - `caller: optional BetaToolUseCaller`

    Which party invoked the tool call: the model directly, or a server tool on its behalf.

    - `BetaDirectCaller object`

      Tool invocation directly from the model.

      - `type: "direct"`

    - `BetaServerToolCaller object`

      Tool invocation generated by a server-side tool.

      - `type: "code_execution_20250825"`

      - `tool_id: string`

        pattern: ^srvtoolu_[a-zA-Z0-9_]+$

    - `BetaServerToolCaller20260120 object`

      - `type: "code_execution_20260120"`

      - `tool_id: string`

        pattern: ^srvtoolu_[a-zA-Z0-9_]+$

### Beta Browser File Upload Config

- `BetaBrowserFileUploadConfig object`

  `file_upload`'s config overrides.

  - `defer_loading: optional boolean or null`

    Defer loading for this member. Must resolve to the same value on every enabled member of the toolset.

  - `enabled: optional boolean or null`

    Whether this member is offered to the model. Default is per member, per the toolset's documentation. A member whose enabled resolves false is withheld from the served schema.

### Beta Browser File Upload Input

- `BetaBrowserFileUploadInput object`

  Set the value of a file-input element to one or more files. The target must be an
  element reference; at least one of paths or document_ids is required.

  - `target: BetaBrowserRefTarget`

    An element on the page, identified by a reference from a prior `read_page` or
    `find` result. References are scoped to the tab that produced them and become
    stale after navigation or a major re-render.

    - `type: "ref"`

    - `ref: string`

      An element reference (e.g. "ref_7") returned by a prior `read_page` or `find` result.

  - `document_ids: optional array of string or null`

    References to files the harness has staged, for deployments where the browser executor cannot read the caller's filesystem.

    minItems: 1

  - `paths: optional array of string or null`

    File paths on the browser executor's filesystem.

    minItems: 1

  - `tab_id: optional string or null`

    Tab to act on. Defaults to the active tab when omitted.

### Beta Browser File Upload Tool Use Block

- `BetaBrowserFileUploadToolUseBlock object`

  - `type: "tool_use"`

    default: tool_use

  - `id: string`

    pattern: ^[a-zA-Z0-9_-]+$

  - `input: BetaBrowserFileUploadInput`

    Set the value of a file-input element to one or more files. The target must be an
    element reference; at least one of paths or document_ids is required.

    - `target: BetaBrowserRefTarget`

      An element on the page, identified by a reference from a prior `read_page` or
      `find` result. References are scoped to the tab that produced them and become
      stale after navigation or a major re-render.

      - `type: "ref"`

      - `ref: string`

        An element reference (e.g. "ref_7") returned by a prior `read_page` or `find` result.

    - `document_ids: optional array of string or null`

      References to files the harness has staged, for deployments where the browser executor cannot read the caller's filesystem.

      minItems: 1

    - `paths: optional array of string or null`

      File paths on the browser executor's filesystem.

      minItems: 1

    - `tab_id: optional string or null`

      Tab to act on. Defaults to the active tab when omitted.

  - `name: "file_upload"`

  - `toolset_name: "browser"`

  - `caller: optional BetaToolUseCaller`

    Which party invoked the tool call: the model directly, or a server tool on its behalf.

    - `BetaDirectCaller object`

      Tool invocation directly from the model.

      - `type: "direct"`

    - `BetaServerToolCaller object`

      Tool invocation generated by a server-side tool.

      - `type: "code_execution_20250825"`

      - `tool_id: string`

        pattern: ^srvtoolu_[a-zA-Z0-9_]+$

    - `BetaServerToolCaller20260120 object`

      - `type: "code_execution_20260120"`

      - `tool_id: string`

        pattern: ^srvtoolu_[a-zA-Z0-9_]+$

### Beta Browser Find Config

- `BetaBrowserFindConfig object`

  `find`'s config overrides.

  - `defer_loading: optional boolean or null`

    Defer loading for this member. Must resolve to the same value on every enabled member of the toolset.

  - `enabled: optional boolean or null`

    Whether this member is offered to the model. Default is per member, per the toolset's documentation. A member whose enabled resolves false is withheld from the served schema.

### Beta Browser Find Input

- `BetaBrowserFindInput object`

  Find elements matching a natural-language description (e.g. "search bar", "add to
  cart button") and return up to 20 matches with element references.

  - `query: string`

    Natural-language description of the element(s) to find.

  - `tab_id: optional string or null`

    Tab to act on. Defaults to the active tab when omitted.

### Beta Browser Find Tool Use Block

- `BetaBrowserFindToolUseBlock object`

  - `type: "tool_use"`

    default: tool_use

  - `id: string`

    pattern: ^[a-zA-Z0-9_-]+$

  - `input: BetaBrowserFindInput`

    Find elements matching a natural-language description (e.g. "search bar", "add to
    cart button") and return up to 20 matches with element references.

    - `query: string`

      Natural-language description of the element(s) to find.

    - `tab_id: optional string or null`

      Tab to act on. Defaults to the active tab when omitted.

  - `name: "find"`

  - `toolset_name: "browser"`

  - `caller: optional BetaToolUseCaller`

    Which party invoked the tool call: the model directly, or a server tool on its behalf.

    - `BetaDirectCaller object`

      Tool invocation directly from the model.

      - `type: "direct"`

    - `BetaServerToolCaller object`

      Tool invocation generated by a server-side tool.

      - `type: "code_execution_20250825"`

      - `tool_id: string`

        pattern: ^srvtoolu_[a-zA-Z0-9_]+$

    - `BetaServerToolCaller20260120 object`

      - `type: "code_execution_20260120"`

      - `tool_id: string`

        pattern: ^srvtoolu_[a-zA-Z0-9_]+$

### Beta Browser Form Input Config

- `BetaBrowserFormInputConfig object`

  `form_input`'s config overrides.

  - `defer_loading: optional boolean or null`

    Defer loading for this member. Must resolve to the same value on every enabled member of the toolset.

  - `enabled: optional boolean or null`

    Whether this member is offered to the model. Default is per member, per the toolset's documentation. A member whose enabled resolves false is withheld from the served schema.

### Beta Browser Form Input Input

- `BetaBrowserFormInputInput object`

  Set the value of a form element (input, textarea, select, checkbox). Use a
  boolean for checkboxes, an option value or text for selects.

  - `target: BetaBrowserRefTarget`

    An element on the page, identified by a reference from a prior `read_page` or
    `find` result. References are scoped to the tab that produced them and become
    stale after navigation or a major re-render.

    - `type: "ref"`

    - `ref: string`

      An element reference (e.g. "ref_7") returned by a prior `read_page` or `find` result.

  - `value: BetaBrowserFormInputValue`

    The value to set.

    - `string`

    - `number`

    - `boolean`

  - `tab_id: optional string or null`

    Tab to act on. Defaults to the active tab when omitted.

### Beta Browser Form Input Tool Use Block

- `BetaBrowserFormInputToolUseBlock object`

  - `type: "tool_use"`

    default: tool_use

  - `id: string`

    pattern: ^[a-zA-Z0-9_-]+$

  - `input: BetaBrowserFormInputInput`

    Set the value of a form element (input, textarea, select, checkbox). Use a
    boolean for checkboxes, an option value or text for selects.

    - `target: BetaBrowserRefTarget`

      An element on the page, identified by a reference from a prior `read_page` or
      `find` result. References are scoped to the tab that produced them and become
      stale after navigation or a major re-render.

      - `type: "ref"`

      - `ref: string`

        An element reference (e.g. "ref_7") returned by a prior `read_page` or `find` result.

    - `value: BetaBrowserFormInputValue`

      The value to set.

      - `string`

      - `number`

      - `boolean`

    - `tab_id: optional string or null`

      Tab to act on. Defaults to the active tab when omitted.

  - `name: "form_input"`

  - `toolset_name: "browser"`

  - `caller: optional BetaToolUseCaller`

    Which party invoked the tool call: the model directly, or a server tool on its behalf.

    - `BetaDirectCaller object`

      Tool invocation directly from the model.

      - `type: "direct"`

    - `BetaServerToolCaller object`

      Tool invocation generated by a server-side tool.

      - `type: "code_execution_20250825"`

      - `tool_id: string`

        pattern: ^srvtoolu_[a-zA-Z0-9_]+$

    - `BetaServerToolCaller20260120 object`

      - `type: "code_execution_20260120"`

      - `tool_id: string`

        pattern: ^srvtoolu_[a-zA-Z0-9_]+$

### Beta Browser Form Input Value

- `BetaBrowserFormInputValue = string or number or boolean`

  - `string`

  - `number`

  - `boolean`

### Beta Browser Get Page Text Config

- `BetaBrowserGetPageTextConfig object`

  `get_page_text`'s config overrides.

  - `defer_loading: optional boolean or null`

    Defer loading for this member. Must resolve to the same value on every enabled member of the toolset.

  - `enabled: optional boolean or null`

    Whether this member is offered to the model. Default is per member, per the toolset's documentation. A member whose enabled resolves false is withheld from the served schema.

### Beta Browser Get Page Text Input

- `BetaBrowserGetPageTextInput object`

  Return the page's visible text content as plain text, prioritizing article
  content. Suited to articles, documentation, and other text-heavy pages.

  - `tab_id: optional string or null`

    Tab to act on. Defaults to the active tab when omitted.

### Beta Browser Get Page Text Tool Use Block

- `BetaBrowserGetPageTextToolUseBlock object`

  - `type: "tool_use"`

    default: tool_use

  - `id: string`

    pattern: ^[a-zA-Z0-9_-]+$

  - `input: BetaBrowserGetPageTextInput`

    Return the page's visible text content as plain text, prioritizing article
    content. Suited to articles, documentation, and other text-heavy pages.

    - `tab_id: optional string or null`

      Tab to act on. Defaults to the active tab when omitted.

  - `name: "get_page_text"`

  - `toolset_name: "browser"`

  - `caller: optional BetaToolUseCaller`

    Which party invoked the tool call: the model directly, or a server tool on its behalf.

    - `BetaDirectCaller object`

      Tool invocation directly from the model.

      - `type: "direct"`

    - `BetaServerToolCaller object`

      Tool invocation generated by a server-side tool.

      - `type: "code_execution_20250825"`

      - `tool_id: string`

        pattern: ^srvtoolu_[a-zA-Z0-9_]+$

    - `BetaServerToolCaller20260120 object`

      - `type: "code_execution_20260120"`

      - `tool_id: string`

        pattern: ^srvtoolu_[a-zA-Z0-9_]+$

### Beta Browser Hold Key Config

- `BetaBrowserHoldKeyConfig object`

  `hold_key`'s config overrides.

  - `defer_loading: optional boolean or null`

    Defer loading for this member. Must resolve to the same value on every enabled member of the toolset.

  - `enabled: optional boolean or null`

    Whether this member is offered to the model. Default is per member, per the toolset's documentation. A member whose enabled resolves false is withheld from the served schema.

### Beta Browser Hold Key Input

- `BetaBrowserHoldKeyInput object`

  Hold a key or key chord down for a duration, then release it. Uses the same key
  names and "+" chord syntax as the key action.

  - `duration: number`

    Seconds to hold the key down (maximum 30).

    minimum: 0, maximum: 30

  - `text: string`

    The key or chord to hold.

  - `tab_id: optional string or null`

    Tab to act on. Defaults to the active tab when omitted.

### Beta Browser Hold Key Tool Use Block

- `BetaBrowserHoldKeyToolUseBlock object`

  - `type: "tool_use"`

    default: tool_use

  - `id: string`

    pattern: ^[a-zA-Z0-9_-]+$

  - `input: BetaBrowserHoldKeyInput`

    Hold a key or key chord down for a duration, then release it. Uses the same key
    names and "+" chord syntax as the key action.

    - `duration: number`

      Seconds to hold the key down (maximum 30).

      minimum: 0, maximum: 30

    - `text: string`

      The key or chord to hold.

    - `tab_id: optional string or null`

      Tab to act on. Defaults to the active tab when omitted.

  - `name: "hold_key"`

  - `toolset_name: "browser"`

  - `caller: optional BetaToolUseCaller`

    Which party invoked the tool call: the model directly, or a server tool on its behalf.

    - `BetaDirectCaller object`

      Tool invocation directly from the model.

      - `type: "direct"`

    - `BetaServerToolCaller object`

      Tool invocation generated by a server-side tool.

      - `type: "code_execution_20250825"`

      - `tool_id: string`

        pattern: ^srvtoolu_[a-zA-Z0-9_]+$

    - `BetaServerToolCaller20260120 object`

      - `type: "code_execution_20260120"`

      - `tool_id: string`

        pattern: ^srvtoolu_[a-zA-Z0-9_]+$

### Beta Browser Hover Config

- `BetaBrowserHoverConfig object`

  `hover`'s config overrides.

  - `defer_loading: optional boolean or null`

    Defer loading for this member. Must resolve to the same value on every enabled member of the toolset.

  - `enabled: optional boolean or null`

    Whether this member is offered to the model. Default is per member, per the toolset's documentation. A member whose enabled resolves false is withheld from the served schema.

### Beta Browser Hover Input

- `BetaBrowserHoverInput object`

  Move the cursor to a coordinate or element without clicking.

  - `target: BetaBrowserClickTarget`

    Where to act: either a viewport coordinate or an element reference.

    - `BetaBrowserCoordinateTarget object`

      A point in the browser viewport, in viewport pixels (the same frame as a
      full-viewport screenshot).

      - `type: "coordinate"`

      - `x: number`

        Pixels from the left edge of the viewport.

        minimum: 0

      - `y: number`

        Pixels from the top edge of the viewport.

        minimum: 0

    - `BetaBrowserRefTarget object`

      An element on the page, identified by a reference from a prior `read_page` or
      `find` result. References are scoped to the tab that produced them and become
      stale after navigation or a major re-render.

      - `type: "ref"`

      - `ref: string`

        An element reference (e.g. "ref_7") returned by a prior `read_page` or `find` result.

  - `tab_id: optional string or null`

    Tab to act on. Defaults to the active tab when omitted.

### Beta Browser Hover Tool Use Block

- `BetaBrowserHoverToolUseBlock object`

  - `type: "tool_use"`

    default: tool_use

  - `id: string`

    pattern: ^[a-zA-Z0-9_-]+$

  - `input: BetaBrowserHoverInput`

    Move the cursor to a coordinate or element without clicking.

    - `target: BetaBrowserClickTarget`

      Where to act: either a viewport coordinate or an element reference.

      - `BetaBrowserCoordinateTarget object`

        A point in the browser viewport, in viewport pixels (the same frame as a
        full-viewport screenshot).

        - `type: "coordinate"`

        - `x: number`

          Pixels from the left edge of the viewport.

          minimum: 0

        - `y: number`

          Pixels from the top edge of the viewport.

          minimum: 0

      - `BetaBrowserRefTarget object`

        An element on the page, identified by a reference from a prior `read_page` or
        `find` result. References are scoped to the tab that produced them and become
        stale after navigation or a major re-render.

        - `type: "ref"`

        - `ref: string`

          An element reference (e.g. "ref_7") returned by a prior `read_page` or `find` result.

    - `tab_id: optional string or null`

      Tab to act on. Defaults to the active tab when omitted.

  - `name: "hover"`

  - `toolset_name: "browser"`

  - `caller: optional BetaToolUseCaller`

    Which party invoked the tool call: the model directly, or a server tool on its behalf.

    - `BetaDirectCaller object`

      Tool invocation directly from the model.

      - `type: "direct"`

    - `BetaServerToolCaller object`

      Tool invocation generated by a server-side tool.

      - `type: "code_execution_20250825"`

      - `tool_id: string`

        pattern: ^srvtoolu_[a-zA-Z0-9_]+$

    - `BetaServerToolCaller20260120 object`

      - `type: "code_execution_20260120"`

      - `tool_id: string`

        pattern: ^srvtoolu_[a-zA-Z0-9_]+$

### Beta Browser JavaScript Exec Config

- `BetaBrowserJavaScriptExecConfig object`

  `javascript_exec`'s config overrides.

  - `defer_loading: optional boolean or null`

    Defer loading for this member. Must resolve to the same value on every enabled member of the toolset.

  - `enabled: optional boolean or null`

    Whether this member is offered to the model. Default is per member, per the toolset's documentation. A member whose enabled resolves false is withheld from the served schema.

### Beta Browser JavaScript Exec Input

- `BetaBrowserJavaScriptExecInput object`

  Execute JavaScript in the page context and return the value of the last
  expression. The code runs with access to the DOM, `window`, and page variables.
  Write the expression you want evaluated — do NOT use `return`.

  - `text: string`

    JavaScript to execute in the page context.

  - `tab_id: optional string or null`

    Tab to act on. Defaults to the active tab when omitted.

### Beta Browser JavaScript Exec Tool Use Block

- `BetaBrowserJavaScriptExecToolUseBlock object`

  - `type: "tool_use"`

    default: tool_use

  - `id: string`

    pattern: ^[a-zA-Z0-9_-]+$

  - `input: BetaBrowserJavaScriptExecInput`

    Execute JavaScript in the page context and return the value of the last
    expression. The code runs with access to the DOM, `window`, and page variables.
    Write the expression you want evaluated — do NOT use `return`.

    - `text: string`

      JavaScript to execute in the page context.

    - `tab_id: optional string or null`

      Tab to act on. Defaults to the active tab when omitted.

  - `name: "javascript_exec"`

  - `toolset_name: "browser"`

  - `caller: optional BetaToolUseCaller`

    Which party invoked the tool call: the model directly, or a server tool on its behalf.

    - `BetaDirectCaller object`

      Tool invocation directly from the model.

      - `type: "direct"`

    - `BetaServerToolCaller object`

      Tool invocation generated by a server-side tool.

      - `type: "code_execution_20250825"`

      - `tool_id: string`

        pattern: ^srvtoolu_[a-zA-Z0-9_]+$

    - `BetaServerToolCaller20260120 object`

      - `type: "code_execution_20260120"`

      - `tool_id: string`

        pattern: ^srvtoolu_[a-zA-Z0-9_]+$

### Beta Browser Key Config

- `BetaBrowserKeyConfig object`

  `key`'s config overrides.

  - `defer_loading: optional boolean or null`

    Defer loading for this member. Must resolve to the same value on every enabled member of the toolset.

  - `enabled: optional boolean or null`

    Whether this member is offered to the model. Default is per member, per the toolset's documentation. A member whose enabled resolves false is withheld from the served schema.

### Beta Browser Key Input

- `BetaBrowserKeyInput object`

  Press a key or key chord. Use "+" to combine modifiers with a key (e.g. "ctrl+a",
  "cmd+shift+p") and space to sequence presses (e.g. "Backspace Backspace Delete").
  Common names like "Return", "Tab", "Escape", "BackSpace" are supported.

  - `text: string`

    The key, chord, or space-separated sequence to press.

  - `repeat: optional number or null`

    Number of times to repeat. Default 1.

    minimum: 1, maximum: 100

  - `tab_id: optional string or null`

    Tab to act on. Defaults to the active tab when omitted.

### Beta Browser Key Tool Use Block

- `BetaBrowserKeyToolUseBlock object`

  - `type: "tool_use"`

    default: tool_use

  - `id: string`

    pattern: ^[a-zA-Z0-9_-]+$

  - `input: BetaBrowserKeyInput`

    Press a key or key chord. Use "+" to combine modifiers with a key (e.g. "ctrl+a",
    "cmd+shift+p") and space to sequence presses (e.g. "Backspace Backspace Delete").
    Common names like "Return", "Tab", "Escape", "BackSpace" are supported.

    - `text: string`

      The key, chord, or space-separated sequence to press.

    - `repeat: optional number or null`

      Number of times to repeat. Default 1.

      minimum: 1, maximum: 100

    - `tab_id: optional string or null`

      Tab to act on. Defaults to the active tab when omitted.

  - `name: "key"`

  - `toolset_name: "browser"`

  - `caller: optional BetaToolUseCaller`

    Which party invoked the tool call: the model directly, or a server tool on its behalf.

    - `BetaDirectCaller object`

      Tool invocation directly from the model.

      - `type: "direct"`

    - `BetaServerToolCaller object`

      Tool invocation generated by a server-side tool.

      - `type: "code_execution_20250825"`

      - `tool_id: string`

        pattern: ^srvtoolu_[a-zA-Z0-9_]+$

    - `BetaServerToolCaller20260120 object`

      - `type: "code_execution_20260120"`

      - `tool_id: string`

        pattern: ^srvtoolu_[a-zA-Z0-9_]+$

### Beta Browser Left Click Config

- `BetaBrowserLeftClickConfig object`

  `left_click`'s config overrides.

  - `defer_loading: optional boolean or null`

    Defer loading for this member. Must resolve to the same value on every enabled member of the toolset.

  - `enabled: optional boolean or null`

    Whether this member is offered to the model. Default is per member, per the toolset's documentation. A member whose enabled resolves false is withheld from the served schema.

### Beta Browser Left Click Drag Config

- `BetaBrowserLeftClickDragConfig object`

  `left_click_drag`'s config overrides.

  - `defer_loading: optional boolean or null`

    Defer loading for this member. Must resolve to the same value on every enabled member of the toolset.

  - `enabled: optional boolean or null`

    Whether this member is offered to the model. Default is per member, per the toolset's documentation. A member whose enabled resolves false is withheld from the served schema.

### Beta Browser Left Click Drag Input

- `BetaBrowserLeftClickDragInput object`

  Press at `from`, drag to `target`, release. Both must be coordinate targets.

  - `from: BetaBrowserCoordinateTarget`

    A point in the browser viewport, in viewport pixels (the same frame as a
    full-viewport screenshot).

    - `type: "coordinate"`

    - `x: number`

      Pixels from the left edge of the viewport.

      minimum: 0

    - `y: number`

      Pixels from the top edge of the viewport.

      minimum: 0

  - `target: BetaBrowserCoordinateTarget`

    A point in the browser viewport, in viewport pixels (the same frame as a
    full-viewport screenshot).

  - `tab_id: optional string or null`

    Tab to act on. Defaults to the active tab when omitted.

### Beta Browser Left Click Drag Tool Use Block

- `BetaBrowserLeftClickDragToolUseBlock object`

  - `type: "tool_use"`

    default: tool_use

  - `id: string`

    pattern: ^[a-zA-Z0-9_-]+$

  - `input: BetaBrowserLeftClickDragInput`

    Press at `from`, drag to `target`, release. Both must be coordinate targets.

    - `from: BetaBrowserCoordinateTarget`

      A point in the browser viewport, in viewport pixels (the same frame as a
      full-viewport screenshot).

      - `type: "coordinate"`

      - `x: number`

        Pixels from the left edge of the viewport.

        minimum: 0

      - `y: number`

        Pixels from the top edge of the viewport.

        minimum: 0

    - `target: BetaBrowserCoordinateTarget`

      A point in the browser viewport, in viewport pixels (the same frame as a
      full-viewport screenshot).

    - `tab_id: optional string or null`

      Tab to act on. Defaults to the active tab when omitted.

  - `name: "left_click_drag"`

  - `toolset_name: "browser"`

  - `caller: optional BetaToolUseCaller`

    Which party invoked the tool call: the model directly, or a server tool on its behalf.

    - `BetaDirectCaller object`

      Tool invocation directly from the model.

      - `type: "direct"`

    - `BetaServerToolCaller object`

      Tool invocation generated by a server-side tool.

      - `type: "code_execution_20250825"`

      - `tool_id: string`

        pattern: ^srvtoolu_[a-zA-Z0-9_]+$

    - `BetaServerToolCaller20260120 object`

      - `type: "code_execution_20260120"`

      - `tool_id: string`

        pattern: ^srvtoolu_[a-zA-Z0-9_]+$

### Beta Browser Left Click Input

- `BetaBrowserLeftClickInput object`

  Left-click at a viewport coordinate or on an element by reference.

  - `target: BetaBrowserClickTarget`

    Where to act: either a viewport coordinate or an element reference.

    - `BetaBrowserCoordinateTarget object`

      A point in the browser viewport, in viewport pixels (the same frame as a
      full-viewport screenshot).

      - `type: "coordinate"`

      - `x: number`

        Pixels from the left edge of the viewport.

        minimum: 0

      - `y: number`

        Pixels from the top edge of the viewport.

        minimum: 0

    - `BetaBrowserRefTarget object`

      An element on the page, identified by a reference from a prior `read_page` or
      `find` result. References are scoped to the tab that produced them and become
      stale after navigation or a major re-render.

      - `type: "ref"`

      - `ref: string`

        An element reference (e.g. "ref_7") returned by a prior `read_page` or `find` result.

  - `modifiers: optional string or null`

    Optional modifier key chord to hold for the duration of this action (e.g. "shift", "ctrl+shift", "cmd+alt").

  - `tab_id: optional string or null`

    Tab to act on. Defaults to the active tab when omitted.

### Beta Browser Left Click Tool Use Block

- `BetaBrowserLeftClickToolUseBlock object`

  - `type: "tool_use"`

    default: tool_use

  - `id: string`

    pattern: ^[a-zA-Z0-9_-]+$

  - `input: BetaBrowserLeftClickInput`

    Left-click at a viewport coordinate or on an element by reference.

    - `target: BetaBrowserClickTarget`

      Where to act: either a viewport coordinate or an element reference.

      - `BetaBrowserCoordinateTarget object`

        A point in the browser viewport, in viewport pixels (the same frame as a
        full-viewport screenshot).

        - `type: "coordinate"`

        - `x: number`

          Pixels from the left edge of the viewport.

          minimum: 0

        - `y: number`

          Pixels from the top edge of the viewport.

          minimum: 0

      - `BetaBrowserRefTarget object`

        An element on the page, identified by a reference from a prior `read_page` or
        `find` result. References are scoped to the tab that produced them and become
        stale after navigation or a major re-render.

        - `type: "ref"`

        - `ref: string`

          An element reference (e.g. "ref_7") returned by a prior `read_page` or `find` result.

    - `modifiers: optional string or null`

      Optional modifier key chord to hold for the duration of this action (e.g. "shift", "ctrl+shift", "cmd+alt").

    - `tab_id: optional string or null`

      Tab to act on. Defaults to the active tab when omitted.

  - `name: "left_click"`

  - `toolset_name: "browser"`

  - `caller: optional BetaToolUseCaller`

    Which party invoked the tool call: the model directly, or a server tool on its behalf.

    - `BetaDirectCaller object`

      Tool invocation directly from the model.

      - `type: "direct"`

    - `BetaServerToolCaller object`

      Tool invocation generated by a server-side tool.

      - `type: "code_execution_20250825"`

      - `tool_id: string`

        pattern: ^srvtoolu_[a-zA-Z0-9_]+$

    - `BetaServerToolCaller20260120 object`

      - `type: "code_execution_20260120"`

      - `tool_id: string`

        pattern: ^srvtoolu_[a-zA-Z0-9_]+$

### Beta Browser Left Mouse Down Config

- `BetaBrowserLeftMouseDownConfig object`

  `left_mouse_down`'s config overrides.

  - `defer_loading: optional boolean or null`

    Defer loading for this member. Must resolve to the same value on every enabled member of the toolset.

  - `enabled: optional boolean or null`

    Whether this member is offered to the model. Default is per member, per the toolset's documentation. A member whose enabled resolves false is withheld from the served schema.

### Beta Browser Left Mouse Down Input

- `BetaBrowserLeftMouseDownInput object`

  Press and hold the left mouse button at a viewport coordinate. Pair with
  left_mouse_up to perform a custom drag.

  - `target: BetaBrowserCoordinateTarget`

    A point in the browser viewport, in viewport pixels (the same frame as a
    full-viewport screenshot).

    - `type: "coordinate"`

    - `x: number`

      Pixels from the left edge of the viewport.

      minimum: 0

    - `y: number`

      Pixels from the top edge of the viewport.

      minimum: 0

  - `tab_id: optional string or null`

    Tab to act on. Defaults to the active tab when omitted.

### Beta Browser Left Mouse Down Tool Use Block

- `BetaBrowserLeftMouseDownToolUseBlock object`

  - `type: "tool_use"`

    default: tool_use

  - `id: string`

    pattern: ^[a-zA-Z0-9_-]+$

  - `input: BetaBrowserLeftMouseDownInput`

    Press and hold the left mouse button at a viewport coordinate. Pair with
    left_mouse_up to perform a custom drag.

    - `target: BetaBrowserCoordinateTarget`

      A point in the browser viewport, in viewport pixels (the same frame as a
      full-viewport screenshot).

      - `type: "coordinate"`

      - `x: number`

        Pixels from the left edge of the viewport.

        minimum: 0

      - `y: number`

        Pixels from the top edge of the viewport.

        minimum: 0

    - `tab_id: optional string or null`

      Tab to act on. Defaults to the active tab when omitted.

  - `name: "left_mouse_down"`

  - `toolset_name: "browser"`

  - `caller: optional BetaToolUseCaller`

    Which party invoked the tool call: the model directly, or a server tool on its behalf.

    - `BetaDirectCaller object`

      Tool invocation directly from the model.

      - `type: "direct"`

    - `BetaServerToolCaller object`

      Tool invocation generated by a server-side tool.

      - `type: "code_execution_20250825"`

      - `tool_id: string`

        pattern: ^srvtoolu_[a-zA-Z0-9_]+$

    - `BetaServerToolCaller20260120 object`

      - `type: "code_execution_20260120"`

      - `tool_id: string`

        pattern: ^srvtoolu_[a-zA-Z0-9_]+$

### Beta Browser Left Mouse Up Config

- `BetaBrowserLeftMouseUpConfig object`

  `left_mouse_up`'s config overrides.

  - `defer_loading: optional boolean or null`

    Defer loading for this member. Must resolve to the same value on every enabled member of the toolset.

  - `enabled: optional boolean or null`

    Whether this member is offered to the model. Default is per member, per the toolset's documentation. A member whose enabled resolves false is withheld from the served schema.

### Beta Browser Left Mouse Up Input

- `BetaBrowserLeftMouseUpInput object`

  Release the left mouse button at a viewport coordinate.

  - `target: BetaBrowserCoordinateTarget`

    A point in the browser viewport, in viewport pixels (the same frame as a
    full-viewport screenshot).

    - `type: "coordinate"`

    - `x: number`

      Pixels from the left edge of the viewport.

      minimum: 0

    - `y: number`

      Pixels from the top edge of the viewport.

      minimum: 0

  - `tab_id: optional string or null`

    Tab to act on. Defaults to the active tab when omitted.

### Beta Browser Left Mouse Up Tool Use Block

- `BetaBrowserLeftMouseUpToolUseBlock object`

  - `type: "tool_use"`

    default: tool_use

  - `id: string`

    pattern: ^[a-zA-Z0-9_-]+$

  - `input: BetaBrowserLeftMouseUpInput`

    Release the left mouse button at a viewport coordinate.

    - `target: BetaBrowserCoordinateTarget`

      A point in the browser viewport, in viewport pixels (the same frame as a
      full-viewport screenshot).

      - `type: "coordinate"`

      - `x: number`

        Pixels from the left edge of the viewport.

        minimum: 0

      - `y: number`

        Pixels from the top edge of the viewport.

        minimum: 0

    - `tab_id: optional string or null`

      Tab to act on. Defaults to the active tab when omitted.

  - `name: "left_mouse_up"`

  - `toolset_name: "browser"`

  - `caller: optional BetaToolUseCaller`

    Which party invoked the tool call: the model directly, or a server tool on its behalf.

    - `BetaDirectCaller object`

      Tool invocation directly from the model.

      - `type: "direct"`

    - `BetaServerToolCaller object`

      Tool invocation generated by a server-side tool.

      - `type: "code_execution_20250825"`

      - `tool_id: string`

        pattern: ^srvtoolu_[a-zA-Z0-9_]+$

    - `BetaServerToolCaller20260120 object`

      - `type: "code_execution_20260120"`

      - `tool_id: string`

        pattern: ^srvtoolu_[a-zA-Z0-9_]+$

### Beta Browser List Tabs Config

- `BetaBrowserListTabsConfig object`

  `list_tabs`'s config overrides.

  - `defer_loading: optional boolean or null`

    Defer loading for this member. Must resolve to the same value on every enabled member of the toolset.

  - `enabled: optional boolean or null`

    Whether this member is offered to the model. Default is per member, per the toolset's documentation. A member whose enabled resolves false is withheld from the served schema.

### Beta Browser List Tabs Input

- `BetaBrowserListTabsInput object`

  List all open tabs with each tab's tab_id, title, and URL.

### Beta Browser List Tabs Tool Use Block

- `BetaBrowserListTabsToolUseBlock object`

  - `type: "tool_use"`

    default: tool_use

  - `id: string`

    pattern: ^[a-zA-Z0-9_-]+$

  - `input: BetaBrowserListTabsInput`

    List all open tabs with each tab's tab_id, title, and URL.

  - `name: "list_tabs"`

  - `toolset_name: "browser"`

  - `caller: optional BetaToolUseCaller`

    Which party invoked the tool call: the model directly, or a server tool on its behalf.

    - `BetaDirectCaller object`

      Tool invocation directly from the model.

      - `type: "direct"`

    - `BetaServerToolCaller object`

      Tool invocation generated by a server-side tool.

      - `type: "code_execution_20250825"`

      - `tool_id: string`

        pattern: ^srvtoolu_[a-zA-Z0-9_]+$

    - `BetaServerToolCaller20260120 object`

      - `type: "code_execution_20260120"`

      - `tool_id: string`

        pattern: ^srvtoolu_[a-zA-Z0-9_]+$

### Beta Browser Middle Click Config

- `BetaBrowserMiddleClickConfig object`

  `middle_click`'s config overrides.

  - `defer_loading: optional boolean or null`

    Defer loading for this member. Must resolve to the same value on every enabled member of the toolset.

  - `enabled: optional boolean or null`

    Whether this member is offered to the model. Default is per member, per the toolset's documentation. A member whose enabled resolves false is withheld from the served schema.

### Beta Browser Middle Click Input

- `BetaBrowserMiddleClickInput object`

  Middle-click at a viewport coordinate or on an element by reference.

  - `target: BetaBrowserClickTarget`

    Where to act: either a viewport coordinate or an element reference.

    - `BetaBrowserCoordinateTarget object`

      A point in the browser viewport, in viewport pixels (the same frame as a
      full-viewport screenshot).

      - `type: "coordinate"`

      - `x: number`

        Pixels from the left edge of the viewport.

        minimum: 0

      - `y: number`

        Pixels from the top edge of the viewport.

        minimum: 0

    - `BetaBrowserRefTarget object`

      An element on the page, identified by a reference from a prior `read_page` or
      `find` result. References are scoped to the tab that produced them and become
      stale after navigation or a major re-render.

      - `type: "ref"`

      - `ref: string`

        An element reference (e.g. "ref_7") returned by a prior `read_page` or `find` result.

  - `modifiers: optional string or null`

    Optional modifier key chord to hold for the duration of this action (e.g. "shift", "ctrl+shift", "cmd+alt").

  - `tab_id: optional string or null`

    Tab to act on. Defaults to the active tab when omitted.

### Beta Browser Middle Click Tool Use Block

- `BetaBrowserMiddleClickToolUseBlock object`

  - `type: "tool_use"`

    default: tool_use

  - `id: string`

    pattern: ^[a-zA-Z0-9_-]+$

  - `input: BetaBrowserMiddleClickInput`

    Middle-click at a viewport coordinate or on an element by reference.

    - `target: BetaBrowserClickTarget`

      Where to act: either a viewport coordinate or an element reference.

      - `BetaBrowserCoordinateTarget object`

        A point in the browser viewport, in viewport pixels (the same frame as a
        full-viewport screenshot).

        - `type: "coordinate"`

        - `x: number`

          Pixels from the left edge of the viewport.

          minimum: 0

        - `y: number`

          Pixels from the top edge of the viewport.

          minimum: 0

      - `BetaBrowserRefTarget object`

        An element on the page, identified by a reference from a prior `read_page` or
        `find` result. References are scoped to the tab that produced them and become
        stale after navigation or a major re-render.

        - `type: "ref"`

        - `ref: string`

          An element reference (e.g. "ref_7") returned by a prior `read_page` or `find` result.

    - `modifiers: optional string or null`

      Optional modifier key chord to hold for the duration of this action (e.g. "shift", "ctrl+shift", "cmd+alt").

    - `tab_id: optional string or null`

      Tab to act on. Defaults to the active tab when omitted.

  - `name: "middle_click"`

  - `toolset_name: "browser"`

  - `caller: optional BetaToolUseCaller`

    Which party invoked the tool call: the model directly, or a server tool on its behalf.

    - `BetaDirectCaller object`

      Tool invocation directly from the model.

      - `type: "direct"`

    - `BetaServerToolCaller object`

      Tool invocation generated by a server-side tool.

      - `type: "code_execution_20250825"`

      - `tool_id: string`

        pattern: ^srvtoolu_[a-zA-Z0-9_]+$

    - `BetaServerToolCaller20260120 object`

      - `type: "code_execution_20260120"`

      - `tool_id: string`

        pattern: ^srvtoolu_[a-zA-Z0-9_]+$

### Beta Browser Mouse Move Config

- `BetaBrowserMouseMoveConfig object`

  `mouse_move`'s config overrides.

  - `defer_loading: optional boolean or null`

    Defer loading for this member. Must resolve to the same value on every enabled member of the toolset.

  - `enabled: optional boolean or null`

    Whether this member is offered to the model. Default is per member, per the toolset's documentation. A member whose enabled resolves false is withheld from the served schema.

### Beta Browser Mouse Move Input

- `BetaBrowserMouseMoveInput object`

  Move the pointer to a viewport coordinate without clicking.

  - `target: BetaBrowserCoordinateTarget`

    A point in the browser viewport, in viewport pixels (the same frame as a
    full-viewport screenshot).

    - `type: "coordinate"`

    - `x: number`

      Pixels from the left edge of the viewport.

      minimum: 0

    - `y: number`

      Pixels from the top edge of the viewport.

      minimum: 0

  - `tab_id: optional string or null`

    Tab to act on. Defaults to the active tab when omitted.

### Beta Browser Mouse Move Tool Use Block

- `BetaBrowserMouseMoveToolUseBlock object`

  - `type: "tool_use"`

    default: tool_use

  - `id: string`

    pattern: ^[a-zA-Z0-9_-]+$

  - `input: BetaBrowserMouseMoveInput`

    Move the pointer to a viewport coordinate without clicking.

    - `target: BetaBrowserCoordinateTarget`

      A point in the browser viewport, in viewport pixels (the same frame as a
      full-viewport screenshot).

      - `type: "coordinate"`

      - `x: number`

        Pixels from the left edge of the viewport.

        minimum: 0

      - `y: number`

        Pixels from the top edge of the viewport.

        minimum: 0

    - `tab_id: optional string or null`

      Tab to act on. Defaults to the active tab when omitted.

  - `name: "mouse_move"`

  - `toolset_name: "browser"`

  - `caller: optional BetaToolUseCaller`

    Which party invoked the tool call: the model directly, or a server tool on its behalf.

    - `BetaDirectCaller object`

      Tool invocation directly from the model.

      - `type: "direct"`

    - `BetaServerToolCaller object`

      Tool invocation generated by a server-side tool.

      - `type: "code_execution_20250825"`

      - `tool_id: string`

        pattern: ^srvtoolu_[a-zA-Z0-9_]+$

    - `BetaServerToolCaller20260120 object`

      - `type: "code_execution_20260120"`

      - `tool_id: string`

        pattern: ^srvtoolu_[a-zA-Z0-9_]+$

### Beta Browser Navigate Config

- `BetaBrowserNavigateConfig object`

  `navigate`'s config overrides.

  - `defer_loading: optional boolean or null`

    Defer loading for this member. Must resolve to the same value on every enabled member of the toolset.

  - `enabled: optional boolean or null`

    Whether this member is offered to the model. Default is per member, per the toolset's documentation. A member whose enabled resolves false is withheld from the served schema.

### Beta Browser Navigate Input

- `BetaBrowserNavigateInput object`

  Navigate to a URL, or go back/forward/reload in history. The protocol may be
  omitted (defaults to https://).

  - `url: string`

    The URL to navigate to, or "back" / "forward" / "reload" for history navigation.

  - `tab_id: optional string or null`

    Tab to act on. Defaults to the active tab when omitted.

### Beta Browser Navigate Tool Use Block

- `BetaBrowserNavigateToolUseBlock object`

  - `type: "tool_use"`

    default: tool_use

  - `id: string`

    pattern: ^[a-zA-Z0-9_-]+$

  - `input: BetaBrowserNavigateInput`

    Navigate to a URL, or go back/forward/reload in history. The protocol may be
    omitted (defaults to https://).

    - `url: string`

      The URL to navigate to, or "back" / "forward" / "reload" for history navigation.

    - `tab_id: optional string or null`

      Tab to act on. Defaults to the active tab when omitted.

  - `name: "navigate"`

  - `toolset_name: "browser"`

  - `caller: optional BetaToolUseCaller`

    Which party invoked the tool call: the model directly, or a server tool on its behalf.

    - `BetaDirectCaller object`

      Tool invocation directly from the model.

      - `type: "direct"`

    - `BetaServerToolCaller object`

      Tool invocation generated by a server-side tool.

      - `type: "code_execution_20250825"`

      - `tool_id: string`

        pattern: ^srvtoolu_[a-zA-Z0-9_]+$

    - `BetaServerToolCaller20260120 object`

      - `type: "code_execution_20260120"`

      - `tool_id: string`

        pattern: ^srvtoolu_[a-zA-Z0-9_]+$

### Beta Browser New Tab Config

- `BetaBrowserNewTabConfig object`

  `new_tab`'s config overrides.

  - `defer_loading: optional boolean or null`

    Defer loading for this member. Must resolve to the same value on every enabled member of the toolset.

  - `enabled: optional boolean or null`

    Whether this member is offered to the model. Default is per member, per the toolset's documentation. A member whose enabled resolves false is withheld from the served schema.

### Beta Browser New Tab Input

- `BetaBrowserNewTabInput object`

  Open a new empty tab and return its tab_id.

### Beta Browser New Tab Tool Use Block

- `BetaBrowserNewTabToolUseBlock object`

  - `type: "tool_use"`

    default: tool_use

  - `id: string`

    pattern: ^[a-zA-Z0-9_-]+$

  - `input: BetaBrowserNewTabInput`

    Open a new empty tab and return its tab_id.

  - `name: "new_tab"`

  - `toolset_name: "browser"`

  - `caller: optional BetaToolUseCaller`

    Which party invoked the tool call: the model directly, or a server tool on its behalf.

    - `BetaDirectCaller object`

      Tool invocation directly from the model.

      - `type: "direct"`

    - `BetaServerToolCaller object`

      Tool invocation generated by a server-side tool.

      - `type: "code_execution_20250825"`

      - `tool_id: string`

        pattern: ^srvtoolu_[a-zA-Z0-9_]+$

    - `BetaServerToolCaller20260120 object`

      - `type: "code_execution_20260120"`

      - `tool_id: string`

        pattern: ^srvtoolu_[a-zA-Z0-9_]+$

### Beta Browser Read Console Config

- `BetaBrowserReadConsoleConfig object`

  `read_console`'s config overrides.

  - `defer_loading: optional boolean or null`

    Defer loading for this member. Must resolve to the same value on every enabled member of the toolset.

  - `enabled: optional boolean or null`

    Whether this member is offered to the model. Default is per member, per the toolset's documentation. A member whose enabled resolves false is withheld from the served schema.

### Beta Browser Read Console Input

- `BetaBrowserReadConsoleInput object`

  Return console output (log entries, errors, warnings) accumulated since the
  driver attached to the tab and since the last read, one line per entry. An empty
  result does not mean no traffic for a tab that predates attach.

  - `tab_id: optional string or null`

    Tab to act on. Defaults to the active tab when omitted.

### Beta Browser Read Console Tool Use Block

- `BetaBrowserReadConsoleToolUseBlock object`

  - `type: "tool_use"`

    default: tool_use

  - `id: string`

    pattern: ^[a-zA-Z0-9_-]+$

  - `input: BetaBrowserReadConsoleInput`

    Return console output (log entries, errors, warnings) accumulated since the
    driver attached to the tab and since the last read, one line per entry. An empty
    result does not mean no traffic for a tab that predates attach.

    - `tab_id: optional string or null`

      Tab to act on. Defaults to the active tab when omitted.

  - `name: "read_console"`

  - `toolset_name: "browser"`

  - `caller: optional BetaToolUseCaller`

    Which party invoked the tool call: the model directly, or a server tool on its behalf.

    - `BetaDirectCaller object`

      Tool invocation directly from the model.

      - `type: "direct"`

    - `BetaServerToolCaller object`

      Tool invocation generated by a server-side tool.

      - `type: "code_execution_20250825"`

      - `tool_id: string`

        pattern: ^srvtoolu_[a-zA-Z0-9_]+$

    - `BetaServerToolCaller20260120 object`

      - `type: "code_execution_20260120"`

      - `tool_id: string`

        pattern: ^srvtoolu_[a-zA-Z0-9_]+$

### Beta Browser Read Network Config

- `BetaBrowserReadNetworkConfig object`

  `read_network`'s config overrides.

  - `defer_loading: optional boolean or null`

    Defer loading for this member. Must resolve to the same value on every enabled member of the toolset.

  - `enabled: optional boolean or null`

    Whether this member is offered to the model. Default is per member, per the toolset's documentation. A member whose enabled resolves false is withheld from the served schema.

### Beta Browser Read Network Input

- `BetaBrowserReadNetworkInput object`

  Return the network requests (method, URL, status, MIME type, timing) recorded
  since the driver attached to the tab and since the last read, one line per entry.
  An empty result does not mean no traffic for a tab that predates attach.

  - `tab_id: optional string or null`

    Tab to act on. Defaults to the active tab when omitted.

### Beta Browser Read Network Tool Use Block

- `BetaBrowserReadNetworkToolUseBlock object`

  - `type: "tool_use"`

    default: tool_use

  - `id: string`

    pattern: ^[a-zA-Z0-9_-]+$

  - `input: BetaBrowserReadNetworkInput`

    Return the network requests (method, URL, status, MIME type, timing) recorded
    since the driver attached to the tab and since the last read, one line per entry.
    An empty result does not mean no traffic for a tab that predates attach.

    - `tab_id: optional string or null`

      Tab to act on. Defaults to the active tab when omitted.

  - `name: "read_network"`

  - `toolset_name: "browser"`

  - `caller: optional BetaToolUseCaller`

    Which party invoked the tool call: the model directly, or a server tool on its behalf.

    - `BetaDirectCaller object`

      Tool invocation directly from the model.

      - `type: "direct"`

    - `BetaServerToolCaller object`

      Tool invocation generated by a server-side tool.

      - `type: "code_execution_20250825"`

      - `tool_id: string`

        pattern: ^srvtoolu_[a-zA-Z0-9_]+$

    - `BetaServerToolCaller20260120 object`

      - `type: "code_execution_20260120"`

      - `tool_id: string`

        pattern: ^srvtoolu_[a-zA-Z0-9_]+$

### Beta Browser Read Page Config

- `BetaBrowserReadPageConfig object`

  `read_page`'s config overrides.

  - `defer_loading: optional boolean or null`

    Defer loading for this member. Must resolve to the same value on every enabled member of the toolset.

  - `enabled: optional boolean or null`

    Whether this member is offered to the model. Default is per member, per the toolset's documentation. A member whose enabled resolves false is withheld from the served schema.

### Beta Browser Read Page Filter

- `BetaBrowserReadPageFilter = "all" or "interactive"`

  - `"all"`

  - `"interactive"`

### Beta Browser Read Page Input

- `BetaBrowserReadPageInput object`

  Return a structured accessibility tree of the page (or the subtree rooted at
  `ref`), with element references like [ref_7] that can be used as targets on later
  actions. Output is capped at 50,000 characters — narrow with `ref` or a smaller
  `depth` when exceeded.

  - `depth: optional number or null`

    Maximum tree depth. Default 15.

    minimum: 1

  - `filter: optional BetaBrowserReadPageFilter or null`

    Which elements to include. Omitted: every visible element. "interactive": interactive elements only. "all": additionally includes off-viewport elements.

    - `"all"`

    - `"interactive"`

  - `ref: optional string or null`

    Element reference to read a subtree from. Omit to read from the page root.

  - `tab_id: optional string or null`

    Tab to act on. Defaults to the active tab when omitted.

### Beta Browser Read Page Tool Use Block

- `BetaBrowserReadPageToolUseBlock object`

  - `type: "tool_use"`

    default: tool_use

  - `id: string`

    pattern: ^[a-zA-Z0-9_-]+$

  - `input: BetaBrowserReadPageInput`

    Return a structured accessibility tree of the page (or the subtree rooted at
    `ref`), with element references like [ref_7] that can be used as targets on later
    actions. Output is capped at 50,000 characters — narrow with `ref` or a smaller
    `depth` when exceeded.

    - `depth: optional number or null`

      Maximum tree depth. Default 15.

      minimum: 1

    - `filter: optional BetaBrowserReadPageFilter or null`

      Which elements to include. Omitted: every visible element. "interactive": interactive elements only. "all": additionally includes off-viewport elements.

      - `"all"`

      - `"interactive"`

    - `ref: optional string or null`

      Element reference to read a subtree from. Omit to read from the page root.

    - `tab_id: optional string or null`

      Tab to act on. Defaults to the active tab when omitted.

  - `name: "read_page"`

  - `toolset_name: "browser"`

  - `caller: optional BetaToolUseCaller`

    Which party invoked the tool call: the model directly, or a server tool on its behalf.

    - `BetaDirectCaller object`

      Tool invocation directly from the model.

      - `type: "direct"`

    - `BetaServerToolCaller object`

      Tool invocation generated by a server-side tool.

      - `type: "code_execution_20250825"`

      - `tool_id: string`

        pattern: ^srvtoolu_[a-zA-Z0-9_]+$

    - `BetaServerToolCaller20260120 object`

      - `type: "code_execution_20260120"`

      - `tool_id: string`

        pattern: ^srvtoolu_[a-zA-Z0-9_]+$

### Beta Browser Ref Target

- `BetaBrowserRefTarget object`

  An element on the page, identified by a reference from a prior `read_page` or
  `find` result. References are scoped to the tab that produced them and become
  stale after navigation or a major re-render.

  - `type: "ref"`

  - `ref: string`

    An element reference (e.g. "ref_7") returned by a prior `read_page` or `find` result.

### Beta Browser Right Click Config

- `BetaBrowserRightClickConfig object`

  `right_click`'s config overrides.

  - `defer_loading: optional boolean or null`

    Defer loading for this member. Must resolve to the same value on every enabled member of the toolset.

  - `enabled: optional boolean or null`

    Whether this member is offered to the model. Default is per member, per the toolset's documentation. A member whose enabled resolves false is withheld from the served schema.

### Beta Browser Right Click Input

- `BetaBrowserRightClickInput object`

  Right-click at a viewport coordinate or on an element by reference.

  - `target: BetaBrowserClickTarget`

    Where to act: either a viewport coordinate or an element reference.

    - `BetaBrowserCoordinateTarget object`

      A point in the browser viewport, in viewport pixels (the same frame as a
      full-viewport screenshot).

      - `type: "coordinate"`

      - `x: number`

        Pixels from the left edge of the viewport.

        minimum: 0

      - `y: number`

        Pixels from the top edge of the viewport.

        minimum: 0

    - `BetaBrowserRefTarget object`

      An element on the page, identified by a reference from a prior `read_page` or
      `find` result. References are scoped to the tab that produced them and become
      stale after navigation or a major re-render.

      - `type: "ref"`

      - `ref: string`

        An element reference (e.g. "ref_7") returned by a prior `read_page` or `find` result.

  - `modifiers: optional string or null`

    Optional modifier key chord to hold for the duration of this action (e.g. "shift", "ctrl+shift", "cmd+alt").

  - `tab_id: optional string or null`

    Tab to act on. Defaults to the active tab when omitted.

### Beta Browser Right Click Tool Use Block

- `BetaBrowserRightClickToolUseBlock object`

  - `type: "tool_use"`

    default: tool_use

  - `id: string`

    pattern: ^[a-zA-Z0-9_-]+$

  - `input: BetaBrowserRightClickInput`

    Right-click at a viewport coordinate or on an element by reference.

    - `target: BetaBrowserClickTarget`

      Where to act: either a viewport coordinate or an element reference.

      - `BetaBrowserCoordinateTarget object`

        A point in the browser viewport, in viewport pixels (the same frame as a
        full-viewport screenshot).

        - `type: "coordinate"`

        - `x: number`

          Pixels from the left edge of the viewport.

          minimum: 0

        - `y: number`

          Pixels from the top edge of the viewport.

          minimum: 0

      - `BetaBrowserRefTarget object`

        An element on the page, identified by a reference from a prior `read_page` or
        `find` result. References are scoped to the tab that produced them and become
        stale after navigation or a major re-render.

        - `type: "ref"`

        - `ref: string`

          An element reference (e.g. "ref_7") returned by a prior `read_page` or `find` result.

    - `modifiers: optional string or null`

      Optional modifier key chord to hold for the duration of this action (e.g. "shift", "ctrl+shift", "cmd+alt").

    - `tab_id: optional string or null`

      Tab to act on. Defaults to the active tab when omitted.

  - `name: "right_click"`

  - `toolset_name: "browser"`

  - `caller: optional BetaToolUseCaller`

    Which party invoked the tool call: the model directly, or a server tool on its behalf.

    - `BetaDirectCaller object`

      Tool invocation directly from the model.

      - `type: "direct"`

    - `BetaServerToolCaller object`

      Tool invocation generated by a server-side tool.

      - `type: "code_execution_20250825"`

      - `tool_id: string`

        pattern: ^srvtoolu_[a-zA-Z0-9_]+$

    - `BetaServerToolCaller20260120 object`

      - `type: "code_execution_20260120"`

      - `tool_id: string`

        pattern: ^srvtoolu_[a-zA-Z0-9_]+$

### Beta Browser Screenshot Config

- `BetaBrowserScreenshotConfig object`

  `screenshot`'s config overrides.

  - `defer_loading: optional boolean or null`

    Defer loading for this member. Must resolve to the same value on every enabled member of the toolset.

  - `enabled: optional boolean or null`

    Whether this member is offered to the model. Default is per member, per the toolset's documentation. A member whose enabled resolves false is withheld from the served schema.

### Beta Browser Screenshot Input

- `BetaBrowserScreenshotInput object`

  Capture the current browser viewport.

  - `tab_id: optional string or null`

    Tab to act on. Defaults to the active tab when omitted.

### Beta Browser Screenshot Tool Use Block

- `BetaBrowserScreenshotToolUseBlock object`

  - `type: "tool_use"`

    default: tool_use

  - `id: string`

    pattern: ^[a-zA-Z0-9_-]+$

  - `input: BetaBrowserScreenshotInput`

    Capture the current browser viewport.

    - `tab_id: optional string or null`

      Tab to act on. Defaults to the active tab when omitted.

  - `name: "screenshot"`

  - `toolset_name: "browser"`

  - `caller: optional BetaToolUseCaller`

    Which party invoked the tool call: the model directly, or a server tool on its behalf.

    - `BetaDirectCaller object`

      Tool invocation directly from the model.

      - `type: "direct"`

    - `BetaServerToolCaller object`

      Tool invocation generated by a server-side tool.

      - `type: "code_execution_20250825"`

      - `tool_id: string`

        pattern: ^srvtoolu_[a-zA-Z0-9_]+$

    - `BetaServerToolCaller20260120 object`

      - `type: "code_execution_20260120"`

      - `tool_id: string`

        pattern: ^srvtoolu_[a-zA-Z0-9_]+$

### Beta Browser Scroll Config

- `BetaBrowserScrollConfig object`

  `scroll`'s config overrides.

  - `defer_loading: optional boolean or null`

    Defer loading for this member. Must resolve to the same value on every enabled member of the toolset.

  - `enabled: optional boolean or null`

    Whether this member is offered to the model. Default is per member, per the toolset's documentation. A member whose enabled resolves false is withheld from the served schema.

### Beta Browser Scroll Direction

- `BetaBrowserScrollDirection = "up" or "down" or "left" or "right"`

  - `"up"`

  - `"down"`

  - `"left"`

  - `"right"`

### Beta Browser Scroll Input

- `BetaBrowserScrollInput object`

  Scroll at a viewport position. `target` must be a coordinate target.

  - `scroll_direction: BetaBrowserScrollDirection`

    - `"up"`

    - `"down"`

    - `"left"`

    - `"right"`

  - `target: BetaBrowserCoordinateTarget`

    A point in the browser viewport, in viewport pixels (the same frame as a
    full-viewport screenshot).

    - `type: "coordinate"`

    - `x: number`

      Pixels from the left edge of the viewport.

      minimum: 0

    - `y: number`

      Pixels from the top edge of the viewport.

      minimum: 0

  - `scroll_amount: optional number or null`

    Scroll-wheel notches (1–10). Default 3.

    minimum: 1, maximum: 10

  - `tab_id: optional string or null`

    Tab to act on. Defaults to the active tab when omitted.

### Beta Browser Scroll To Config

- `BetaBrowserScrollToConfig object`

  `scroll_to`'s config overrides.

  - `defer_loading: optional boolean or null`

    Defer loading for this member. Must resolve to the same value on every enabled member of the toolset.

  - `enabled: optional boolean or null`

    Whether this member is offered to the model. Default is per member, per the toolset's documentation. A member whose enabled resolves false is withheld from the served schema.

### Beta Browser Scroll To Input

- `BetaBrowserScrollToInput object`

  Scroll an element into view.

  - `target: BetaBrowserRefTarget`

    An element on the page, identified by a reference from a prior `read_page` or
    `find` result. References are scoped to the tab that produced them and become
    stale after navigation or a major re-render.

    - `type: "ref"`

    - `ref: string`

      An element reference (e.g. "ref_7") returned by a prior `read_page` or `find` result.

  - `tab_id: optional string or null`

    Tab to act on. Defaults to the active tab when omitted.

### Beta Browser Scroll To Tool Use Block

- `BetaBrowserScrollToToolUseBlock object`

  - `type: "tool_use"`

    default: tool_use

  - `id: string`

    pattern: ^[a-zA-Z0-9_-]+$

  - `input: BetaBrowserScrollToInput`

    Scroll an element into view.

    - `target: BetaBrowserRefTarget`

      An element on the page, identified by a reference from a prior `read_page` or
      `find` result. References are scoped to the tab that produced them and become
      stale after navigation or a major re-render.

      - `type: "ref"`

      - `ref: string`

        An element reference (e.g. "ref_7") returned by a prior `read_page` or `find` result.

    - `tab_id: optional string or null`

      Tab to act on. Defaults to the active tab when omitted.

  - `name: "scroll_to"`

  - `toolset_name: "browser"`

  - `caller: optional BetaToolUseCaller`

    Which party invoked the tool call: the model directly, or a server tool on its behalf.

    - `BetaDirectCaller object`

      Tool invocation directly from the model.

      - `type: "direct"`

    - `BetaServerToolCaller object`

      Tool invocation generated by a server-side tool.

      - `type: "code_execution_20250825"`

      - `tool_id: string`

        pattern: ^srvtoolu_[a-zA-Z0-9_]+$

    - `BetaServerToolCaller20260120 object`

      - `type: "code_execution_20260120"`

      - `tool_id: string`

        pattern: ^srvtoolu_[a-zA-Z0-9_]+$

### Beta Browser Scroll Tool Use Block

- `BetaBrowserScrollToolUseBlock object`

  - `type: "tool_use"`

    default: tool_use

  - `id: string`

    pattern: ^[a-zA-Z0-9_-]+$

  - `input: BetaBrowserScrollInput`

    Scroll at a viewport position. `target` must be a coordinate target.

    - `scroll_direction: BetaBrowserScrollDirection`

      - `"up"`

      - `"down"`

      - `"left"`

      - `"right"`

    - `target: BetaBrowserCoordinateTarget`

      A point in the browser viewport, in viewport pixels (the same frame as a
      full-viewport screenshot).

      - `type: "coordinate"`

      - `x: number`

        Pixels from the left edge of the viewport.

        minimum: 0

      - `y: number`

        Pixels from the top edge of the viewport.

        minimum: 0

    - `scroll_amount: optional number or null`

      Scroll-wheel notches (1–10). Default 3.

      minimum: 1, maximum: 10

    - `tab_id: optional string or null`

      Tab to act on. Defaults to the active tab when omitted.

  - `name: "scroll"`

  - `toolset_name: "browser"`

  - `caller: optional BetaToolUseCaller`

    Which party invoked the tool call: the model directly, or a server tool on its behalf.

    - `BetaDirectCaller object`

      Tool invocation directly from the model.

      - `type: "direct"`

    - `BetaServerToolCaller object`

      Tool invocation generated by a server-side tool.

      - `type: "code_execution_20250825"`

      - `tool_id: string`

        pattern: ^srvtoolu_[a-zA-Z0-9_]+$

    - `BetaServerToolCaller20260120 object`

      - `type: "code_execution_20260120"`

      - `tool_id: string`

        pattern: ^srvtoolu_[a-zA-Z0-9_]+$

### Beta Browser State Block Param

- `BetaBrowserStateBlockParam object`

  The caller's browser state after a browser toolset member call —
  the full inventory of open tabs, which tab is active, and any side
  effects (tabs opened, download state changes) the call produced.

  At most one per `tool_result`, only on a non-error result answering a
  browser toolset member `tool_use`. The server renders the
  model-visible text from it; the model never sees the raw fields.

  - `type: "browser_state"`

  - `tabs: array of BetaBrowserStateTabEntry`

    All tabs open in the browser after this call — the full inventory, not a delta. May be empty. Whenever non-empty, exactly one entry carries `active: true`.

    maxItems: 100

    - `tab_id: string`

      The caller-assigned identifier for this tab, unique within the inventory.

      minLength: 1, maxLength: 4096, pattern: ^[^\x00-\x1f\x7f-\x9f\u2028\u2029]*$

    - `title: string`

      The title of the page the tab is showing. May be empty.

      maxLength: 4096, pattern: ^[^\x00-\x1f\x7f-\x9f\u2028\u2029]*$

    - `url: string`

      The URL of the page the tab is showing. May be empty.

      maxLength: 4096, pattern: ^[^\x00-\x1f\x7f-\x9f\u2028\u2029]*$

    - `active: optional boolean`

      Whether this tab is the active tab after this call. Whenever `tabs` is non-empty, exactly one entry is marked `active: true`.

  - `cache_control: optional BetaCacheControlEphemeral or null`

    Create a cache control breakpoint at this content block.

    - `type: "ephemeral"`

    - `ttl: optional "5m" or "1h"`

      The time-to-live for the cache control breakpoint.

      This may be one the following values:

      - `5m`: 5 minutes
      - `1h`: 1 hour

      Defaults to `5m`. See [prompt caching pricing](https://platform.claude.com/docs/en/build-with-claude/prompt-caching?sdk=http) for details.

      - `"5m"`

      - `"1h"`

  - `state_changes: optional array of BetaBrowserStateChange or null`

    Tabs opened and download state changes during this call. "Nothing to report" is expressed by omitting the field, never by an empty list.

    minItems: 1, maxItems: 200

    - `BetaBrowserStateChangeTabOpened object`

      A tab this call's execution opened that remains open at its end —
      the creation delta of the `tabs` inventory, not an event log.

      Carries only the `tab_id`; the tab's `title` and `url` live on its
      `tabs` entry, which must include the same `tab_id`. A tab opened
      during a failed call gets no deferred `tab_opened`; it simply appears
      in the next result's `tabs` inventory.

      - `type: "tab_opened"`

      - `tab_id: string`

        The `tab_id` of the opened tab, present in `tabs`.

        minLength: 1, maxLength: 4096, pattern: ^[^\x00-\x1f\x7f-\x9f\u2028\u2029]*$

    - `BetaBrowserStateChangeDownloadStarted object`

      A file download that started during this call.

      - `type: "download_started"`

      - `download_id: string`

        The caller-assigned identifier for this download, stable across the state changes reporting it.

        minLength: 1, maxLength: 4096, pattern: ^[^\x00-\x1f\x7f-\x9f\u2028\u2029]*$

      - `url: string`

        The final post-redirect URL the download was served from.

        maxLength: 4096, pattern: ^[^\x00-\x1f\x7f-\x9f\u2028\u2029]*$

    - `BetaBrowserStateChangeDownloadCompleted object`

      A file download that finished during this call, reported with the
      same `download_id` as its `download_started` — or without a prior
      `download_started`, when the download finished during the call that
      started it (at most one state change per `download_id` per result).

      - `type: "download_completed"`

      - `download_id: string`

        The caller-assigned identifier for this download, stable across the state changes reporting it.

        minLength: 1, maxLength: 4096, pattern: ^[^\x00-\x1f\x7f-\x9f\u2028\u2029]*$

      - `url: string`

        The final post-redirect URL the download was served from.

        maxLength: 4096, pattern: ^[^\x00-\x1f\x7f-\x9f\u2028\u2029]*$

      - `path: optional string or null`

        Where the executor saved the file, on the executor's filesystem. Only included when another tool in the same environment can read the file at that path.

        maxLength: 4096, pattern: ^[^\x00-\x1f\x7f-\x9f\u2028\u2029]*$

      - `size_bytes: optional number or null`

        The completed download's size.

        minimum: 0

    - `BetaBrowserStateChangeDownloadFailed object`

      A file download that failed — or was cancelled — during this call.

      - `type: "download_failed"`

      - `download_id: string`

        The caller-assigned identifier for this download, stable across the state changes reporting it.

        minLength: 1, maxLength: 4096, pattern: ^[^\x00-\x1f\x7f-\x9f\u2028\u2029]*$

      - `url: string`

        The final post-redirect URL the download was served from.

        maxLength: 4096, pattern: ^[^\x00-\x1f\x7f-\x9f\u2028\u2029]*$

      - `error: optional string or null`

        The failure or cancellation detail, when known.

        maxLength: 4096, pattern: ^[^\x00-\x1f\x7f-\x9f\u2028\u2029]*$

### Beta Browser State Change

- `BetaBrowserStateChange = BetaBrowserStateChangeTabOpened or BetaBrowserStateChangeDownloadStarted or BetaBrowserStateChangeDownloadCompleted or BetaBrowserStateChangeDownloadFailed`

  - `BetaBrowserStateChangeTabOpened object`

    A tab this call's execution opened that remains open at its end —
    the creation delta of the `tabs` inventory, not an event log.

    Carries only the `tab_id`; the tab's `title` and `url` live on its
    `tabs` entry, which must include the same `tab_id`. A tab opened
    during a failed call gets no deferred `tab_opened`; it simply appears
    in the next result's `tabs` inventory.

    - `type: "tab_opened"`

    - `tab_id: string`

      The `tab_id` of the opened tab, present in `tabs`.

      minLength: 1, maxLength: 4096, pattern: ^[^\x00-\x1f\x7f-\x9f\u2028\u2029]*$

  - `BetaBrowserStateChangeDownloadStarted object`

    A file download that started during this call.

    - `type: "download_started"`

    - `download_id: string`

      The caller-assigned identifier for this download, stable across the state changes reporting it.

      minLength: 1, maxLength: 4096, pattern: ^[^\x00-\x1f\x7f-\x9f\u2028\u2029]*$

    - `url: string`

      The final post-redirect URL the download was served from.

      maxLength: 4096, pattern: ^[^\x00-\x1f\x7f-\x9f\u2028\u2029]*$

  - `BetaBrowserStateChangeDownloadCompleted object`

    A file download that finished during this call, reported with the
    same `download_id` as its `download_started` — or without a prior
    `download_started`, when the download finished during the call that
    started it (at most one state change per `download_id` per result).

    - `type: "download_completed"`

    - `download_id: string`

      The caller-assigned identifier for this download, stable across the state changes reporting it.

      minLength: 1, maxLength: 4096, pattern: ^[^\x00-\x1f\x7f-\x9f\u2028\u2029]*$

    - `url: string`

      The final post-redirect URL the download was served from.

      maxLength: 4096, pattern: ^[^\x00-\x1f\x7f-\x9f\u2028\u2029]*$

    - `path: optional string or null`

      Where the executor saved the file, on the executor's filesystem. Only included when another tool in the same environment can read the file at that path.

      maxLength: 4096, pattern: ^[^\x00-\x1f\x7f-\x9f\u2028\u2029]*$

    - `size_bytes: optional number or null`

      The completed download's size.

      minimum: 0

  - `BetaBrowserStateChangeDownloadFailed object`

    A file download that failed — or was cancelled — during this call.

    - `type: "download_failed"`

    - `download_id: string`

      The caller-assigned identifier for this download, stable across the state changes reporting it.

      minLength: 1, maxLength: 4096, pattern: ^[^\x00-\x1f\x7f-\x9f\u2028\u2029]*$

    - `url: string`

      The final post-redirect URL the download was served from.

      maxLength: 4096, pattern: ^[^\x00-\x1f\x7f-\x9f\u2028\u2029]*$

    - `error: optional string or null`

      The failure or cancellation detail, when known.

      maxLength: 4096, pattern: ^[^\x00-\x1f\x7f-\x9f\u2028\u2029]*$

### Beta Browser State Change Download Completed

- `BetaBrowserStateChangeDownloadCompleted object`

  A file download that finished during this call, reported with the
  same `download_id` as its `download_started` — or without a prior
  `download_started`, when the download finished during the call that
  started it (at most one state change per `download_id` per result).

  - `type: "download_completed"`

  - `download_id: string`

    The caller-assigned identifier for this download, stable across the state changes reporting it.

    minLength: 1, maxLength: 4096, pattern: ^[^\x00-\x1f\x7f-\x9f\u2028\u2029]*$

  - `url: string`

    The final post-redirect URL the download was served from.

    maxLength: 4096, pattern: ^[^\x00-\x1f\x7f-\x9f\u2028\u2029]*$

  - `path: optional string or null`

    Where the executor saved the file, on the executor's filesystem. Only included when another tool in the same environment can read the file at that path.

    maxLength: 4096, pattern: ^[^\x00-\x1f\x7f-\x9f\u2028\u2029]*$

  - `size_bytes: optional number or null`

    The completed download's size.

    minimum: 0

### Beta Browser State Change Download Failed

- `BetaBrowserStateChangeDownloadFailed object`

  A file download that failed — or was cancelled — during this call.

  - `type: "download_failed"`

  - `download_id: string`

    The caller-assigned identifier for this download, stable across the state changes reporting it.

    minLength: 1, maxLength: 4096, pattern: ^[^\x00-\x1f\x7f-\x9f\u2028\u2029]*$

  - `url: string`

    The final post-redirect URL the download was served from.

    maxLength: 4096, pattern: ^[^\x00-\x1f\x7f-\x9f\u2028\u2029]*$

  - `error: optional string or null`

    The failure or cancellation detail, when known.

    maxLength: 4096, pattern: ^[^\x00-\x1f\x7f-\x9f\u2028\u2029]*$

### Beta Browser State Change Download Started

- `BetaBrowserStateChangeDownloadStarted object`

  A file download that started during this call.

  - `type: "download_started"`

  - `download_id: string`

    The caller-assigned identifier for this download, stable across the state changes reporting it.

    minLength: 1, maxLength: 4096, pattern: ^[^\x00-\x1f\x7f-\x9f\u2028\u2029]*$

  - `url: string`

    The final post-redirect URL the download was served from.

    maxLength: 4096, pattern: ^[^\x00-\x1f\x7f-\x9f\u2028\u2029]*$

### Beta Browser State Change Tab Opened

- `BetaBrowserStateChangeTabOpened object`

  A tab this call's execution opened that remains open at its end —
  the creation delta of the `tabs` inventory, not an event log.

  Carries only the `tab_id`; the tab's `title` and `url` live on its
  `tabs` entry, which must include the same `tab_id`. A tab opened
  during a failed call gets no deferred `tab_opened`; it simply appears
  in the next result's `tabs` inventory.

  - `type: "tab_opened"`

  - `tab_id: string`

    The `tab_id` of the opened tab, present in `tabs`.

    minLength: 1, maxLength: 4096, pattern: ^[^\x00-\x1f\x7f-\x9f\u2028\u2029]*$

### Beta Browser State Tab Entry

- `BetaBrowserStateTabEntry object`

  One open browser tab reported in a `browser_state` block's `tabs`
  inventory.

  `tab_id` is the caller-assigned identifier for the tab; `title` and
  `url` describe the page the tab is currently showing and may be empty
  strings (a blank tab legitimately has both empty). `active` marks the
  tab that is active after this call; whenever `tabs` is non-empty,
  exactly one entry is marked.

  - `tab_id: string`

    The caller-assigned identifier for this tab, unique within the inventory.

    minLength: 1, maxLength: 4096, pattern: ^[^\x00-\x1f\x7f-\x9f\u2028\u2029]*$

  - `title: string`

    The title of the page the tab is showing. May be empty.

    maxLength: 4096, pattern: ^[^\x00-\x1f\x7f-\x9f\u2028\u2029]*$

  - `url: string`

    The URL of the page the tab is showing. May be empty.

    maxLength: 4096, pattern: ^[^\x00-\x1f\x7f-\x9f\u2028\u2029]*$

  - `active: optional boolean`

    Whether this tab is the active tab after this call. Whenever `tabs` is non-empty, exactly one entry is marked `active: true`.

### Beta Browser Switch Tab Config

- `BetaBrowserSwitchTabConfig object`

  `switch_tab`'s config overrides.

  - `defer_loading: optional boolean or null`

    Defer loading for this member. Must resolve to the same value on every enabled member of the toolset.

  - `enabled: optional boolean or null`

    Whether this member is offered to the model. Default is per member, per the toolset's documentation. A member whose enabled resolves false is withheld from the served schema.

### Beta Browser Switch Tab Input

- `BetaBrowserSwitchTabInput object`

  Make the tab with the given tab_id the active tab — the tab that actions without
  a tab_id apply to.

  - `tab_id: string`

    The tab to switch to.

### Beta Browser Switch Tab Tool Use Block

- `BetaBrowserSwitchTabToolUseBlock object`

  - `type: "tool_use"`

    default: tool_use

  - `id: string`

    pattern: ^[a-zA-Z0-9_-]+$

  - `input: BetaBrowserSwitchTabInput`

    Make the tab with the given tab_id the active tab — the tab that actions without
    a tab_id apply to.

    - `tab_id: string`

      The tab to switch to.

  - `name: "switch_tab"`

  - `toolset_name: "browser"`

  - `caller: optional BetaToolUseCaller`

    Which party invoked the tool call: the model directly, or a server tool on its behalf.

    - `BetaDirectCaller object`

      Tool invocation directly from the model.

      - `type: "direct"`

    - `BetaServerToolCaller object`

      Tool invocation generated by a server-side tool.

      - `type: "code_execution_20250825"`

      - `tool_id: string`

        pattern: ^srvtoolu_[a-zA-Z0-9_]+$

    - `BetaServerToolCaller20260120 object`

      - `type: "code_execution_20260120"`

      - `tool_id: string`

        pattern: ^srvtoolu_[a-zA-Z0-9_]+$

### Beta Browser Tool Use Block

- `BetaBrowserToolUseBlock = BetaBrowserNavigateToolUseBlock or BetaBrowserListTabsToolUseBlock or BetaBrowserNewTabToolUseBlock or 28 more`

  - `BetaBrowserNavigateToolUseBlock object`

    - `type: "tool_use"`

      default: tool_use

    - `id: string`

      pattern: ^[a-zA-Z0-9_-]+$

    - `input: BetaBrowserNavigateInput`

      Navigate to a URL, or go back/forward/reload in history. The protocol may be
      omitted (defaults to https://).

      - `url: string`

        The URL to navigate to, or "back" / "forward" / "reload" for history navigation.

      - `tab_id: optional string or null`

        Tab to act on. Defaults to the active tab when omitted.

    - `name: "navigate"`

    - `toolset_name: "browser"`

    - `caller: optional BetaToolUseCaller`

      Which party invoked the tool call: the model directly, or a server tool on its behalf.

      - `BetaDirectCaller object`

        Tool invocation directly from the model.

        - `type: "direct"`

      - `BetaServerToolCaller object`

        Tool invocation generated by a server-side tool.

        - `type: "code_execution_20250825"`

        - `tool_id: string`

          pattern: ^srvtoolu_[a-zA-Z0-9_]+$

      - `BetaServerToolCaller20260120 object`

        - `type: "code_execution_20260120"`

        - `tool_id: string`

          pattern: ^srvtoolu_[a-zA-Z0-9_]+$

  - `BetaBrowserListTabsToolUseBlock object`

    - `type: "tool_use"`

      default: tool_use

    - `id: string`

      pattern: ^[a-zA-Z0-9_-]+$

    - `input: BetaBrowserListTabsInput`

      List all open tabs with each tab's tab_id, title, and URL.

    - `name: "list_tabs"`

    - `toolset_name: "browser"`

    - `caller: optional BetaToolUseCaller`

      Which party invoked the tool call: the model directly, or a server tool on its behalf.

  - `BetaBrowserNewTabToolUseBlock object`

    - `type: "tool_use"`

      default: tool_use

    - `id: string`

      pattern: ^[a-zA-Z0-9_-]+$

    - `input: BetaBrowserNewTabInput`

      Open a new empty tab and return its tab_id.

    - `name: "new_tab"`

    - `toolset_name: "browser"`

    - `caller: optional BetaToolUseCaller`

      Which party invoked the tool call: the model directly, or a server tool on its behalf.

  - `BetaBrowserSwitchTabToolUseBlock object`

    - `type: "tool_use"`

      default: tool_use

    - `id: string`

      pattern: ^[a-zA-Z0-9_-]+$

    - `input: BetaBrowserSwitchTabInput`

      Make the tab with the given tab_id the active tab — the tab that actions without
      a tab_id apply to.

      - `tab_id: string`

        The tab to switch to.

    - `name: "switch_tab"`

    - `toolset_name: "browser"`

    - `caller: optional BetaToolUseCaller`

      Which party invoked the tool call: the model directly, or a server tool on its behalf.

  - `BetaBrowserCloseTabToolUseBlock object`

    - `type: "tool_use"`

      default: tool_use

    - `id: string`

      pattern: ^[a-zA-Z0-9_-]+$

    - `input: BetaBrowserCloseTabInput`

      Close the tab with the given tab_id.

      - `tab_id: string`

        The tab to close.

    - `name: "close_tab"`

    - `toolset_name: "browser"`

    - `caller: optional BetaToolUseCaller`

      Which party invoked the tool call: the model directly, or a server tool on its behalf.

  - `BetaBrowserReadPageToolUseBlock object`

    - `type: "tool_use"`

      default: tool_use

    - `id: string`

      pattern: ^[a-zA-Z0-9_-]+$

    - `input: BetaBrowserReadPageInput`

      Return a structured accessibility tree of the page (or the subtree rooted at
      `ref`), with element references like [ref_7] that can be used as targets on later
      actions. Output is capped at 50,000 characters — narrow with `ref` or a smaller
      `depth` when exceeded.

      - `depth: optional number or null`

        Maximum tree depth. Default 15.

        minimum: 1

      - `filter: optional BetaBrowserReadPageFilter or null`

        Which elements to include. Omitted: every visible element. "interactive": interactive elements only. "all": additionally includes off-viewport elements.

        - `"all"`

        - `"interactive"`

      - `ref: optional string or null`

        Element reference to read a subtree from. Omit to read from the page root.

      - `tab_id: optional string or null`

        Tab to act on. Defaults to the active tab when omitted.

    - `name: "read_page"`

    - `toolset_name: "browser"`

    - `caller: optional BetaToolUseCaller`

      Which party invoked the tool call: the model directly, or a server tool on its behalf.

  - `BetaBrowserGetPageTextToolUseBlock object`

    - `type: "tool_use"`

      default: tool_use

    - `id: string`

      pattern: ^[a-zA-Z0-9_-]+$

    - `input: BetaBrowserGetPageTextInput`

      Return the page's visible text content as plain text, prioritizing article
      content. Suited to articles, documentation, and other text-heavy pages.

      - `tab_id: optional string or null`

        Tab to act on. Defaults to the active tab when omitted.

    - `name: "get_page_text"`

    - `toolset_name: "browser"`

    - `caller: optional BetaToolUseCaller`

      Which party invoked the tool call: the model directly, or a server tool on its behalf.

  - `BetaBrowserReadConsoleToolUseBlock object`

    - `type: "tool_use"`

      default: tool_use

    - `id: string`

      pattern: ^[a-zA-Z0-9_-]+$

    - `input: BetaBrowserReadConsoleInput`

      Return console output (log entries, errors, warnings) accumulated since the
      driver attached to the tab and since the last read, one line per entry. An empty
      result does not mean no traffic for a tab that predates attach.

      - `tab_id: optional string or null`

        Tab to act on. Defaults to the active tab when omitted.

    - `name: "read_console"`

    - `toolset_name: "browser"`

    - `caller: optional BetaToolUseCaller`

      Which party invoked the tool call: the model directly, or a server tool on its behalf.

  - `BetaBrowserReadNetworkToolUseBlock object`

    - `type: "tool_use"`

      default: tool_use

    - `id: string`

      pattern: ^[a-zA-Z0-9_-]+$

    - `input: BetaBrowserReadNetworkInput`

      Return the network requests (method, URL, status, MIME type, timing) recorded
      since the driver attached to the tab and since the last read, one line per entry.
      An empty result does not mean no traffic for a tab that predates attach.

      - `tab_id: optional string or null`

        Tab to act on. Defaults to the active tab when omitted.

    - `name: "read_network"`

    - `toolset_name: "browser"`

    - `caller: optional BetaToolUseCaller`

      Which party invoked the tool call: the model directly, or a server tool on its behalf.

  - `BetaBrowserFindToolUseBlock object`

    - `type: "tool_use"`

      default: tool_use

    - `id: string`

      pattern: ^[a-zA-Z0-9_-]+$

    - `input: BetaBrowserFindInput`

      Find elements matching a natural-language description (e.g. "search bar", "add to
      cart button") and return up to 20 matches with element references.

      - `query: string`

        Natural-language description of the element(s) to find.

      - `tab_id: optional string or null`

        Tab to act on. Defaults to the active tab when omitted.

    - `name: "find"`

    - `toolset_name: "browser"`

    - `caller: optional BetaToolUseCaller`

      Which party invoked the tool call: the model directly, or a server tool on its behalf.

  - `BetaBrowserFormInputToolUseBlock object`

    - `type: "tool_use"`

      default: tool_use

    - `id: string`

      pattern: ^[a-zA-Z0-9_-]+$

    - `input: BetaBrowserFormInputInput`

      Set the value of a form element (input, textarea, select, checkbox). Use a
      boolean for checkboxes, an option value or text for selects.

      - `target: BetaBrowserRefTarget`

        An element on the page, identified by a reference from a prior `read_page` or
        `find` result. References are scoped to the tab that produced them and become
        stale after navigation or a major re-render.

        - `type: "ref"`

        - `ref: string`

          An element reference (e.g. "ref_7") returned by a prior `read_page` or `find` result.

      - `value: BetaBrowserFormInputValue`

        The value to set.

        - `string`

        - `number`

        - `boolean`

      - `tab_id: optional string or null`

        Tab to act on. Defaults to the active tab when omitted.

    - `name: "form_input"`

    - `toolset_name: "browser"`

    - `caller: optional BetaToolUseCaller`

      Which party invoked the tool call: the model directly, or a server tool on its behalf.

  - `BetaBrowserFileUploadToolUseBlock object`

    - `type: "tool_use"`

      default: tool_use

    - `id: string`

      pattern: ^[a-zA-Z0-9_-]+$

    - `input: BetaBrowserFileUploadInput`

      Set the value of a file-input element to one or more files. The target must be an
      element reference; at least one of paths or document_ids is required.

      - `target: BetaBrowserRefTarget`

        An element on the page, identified by a reference from a prior `read_page` or
        `find` result. References are scoped to the tab that produced them and become
        stale after navigation or a major re-render.

      - `document_ids: optional array of string or null`

        References to files the harness has staged, for deployments where the browser executor cannot read the caller's filesystem.

        minItems: 1

      - `paths: optional array of string or null`

        File paths on the browser executor's filesystem.

        minItems: 1

      - `tab_id: optional string or null`

        Tab to act on. Defaults to the active tab when omitted.

    - `name: "file_upload"`

    - `toolset_name: "browser"`

    - `caller: optional BetaToolUseCaller`

      Which party invoked the tool call: the model directly, or a server tool on its behalf.

  - `BetaBrowserScrollToToolUseBlock object`

    - `type: "tool_use"`

      default: tool_use

    - `id: string`

      pattern: ^[a-zA-Z0-9_-]+$

    - `input: BetaBrowserScrollToInput`

      Scroll an element into view.

      - `target: BetaBrowserRefTarget`

        An element on the page, identified by a reference from a prior `read_page` or
        `find` result. References are scoped to the tab that produced them and become
        stale after navigation or a major re-render.

      - `tab_id: optional string or null`

        Tab to act on. Defaults to the active tab when omitted.

    - `name: "scroll_to"`

    - `toolset_name: "browser"`

    - `caller: optional BetaToolUseCaller`

      Which party invoked the tool call: the model directly, or a server tool on its behalf.

  - `BetaBrowserScreenshotToolUseBlock object`

    - `type: "tool_use"`

      default: tool_use

    - `id: string`

      pattern: ^[a-zA-Z0-9_-]+$

    - `input: BetaBrowserScreenshotInput`

      Capture the current browser viewport.

      - `tab_id: optional string or null`

        Tab to act on. Defaults to the active tab when omitted.

    - `name: "screenshot"`

    - `toolset_name: "browser"`

    - `caller: optional BetaToolUseCaller`

      Which party invoked the tool call: the model directly, or a server tool on its behalf.

  - `BetaBrowserZoomToolUseBlock object`

    - `type: "tool_use"`

      default: tool_use

    - `id: string`

      pattern: ^[a-zA-Z0-9_-]+$

    - `input: BetaBrowserZoomInput`

      Return a cropped screenshot of the given viewport region, scaled up for closer
      inspection — useful for small icons, buttons, or text. Coordinates are in the
      same viewport-pixel space as a full screenshot.

      - `region: array of number`

        [x0, y0, x1, y1] in viewport pixels.

        minItems: 4, maxItems: 4

      - `tab_id: optional string or null`

        Tab to act on. Defaults to the active tab when omitted.

    - `name: "zoom"`

    - `toolset_name: "browser"`

    - `caller: optional BetaToolUseCaller`

      Which party invoked the tool call: the model directly, or a server tool on its behalf.

  - `BetaBrowserLeftClickToolUseBlock object`

    - `type: "tool_use"`

      default: tool_use

    - `id: string`

      pattern: ^[a-zA-Z0-9_-]+$

    - `input: BetaBrowserLeftClickInput`

      Left-click at a viewport coordinate or on an element by reference.

      - `target: BetaBrowserClickTarget`

        Where to act: either a viewport coordinate or an element reference.

        - `BetaBrowserCoordinateTarget object`

          A point in the browser viewport, in viewport pixels (the same frame as a
          full-viewport screenshot).

          - `type: "coordinate"`

          - `x: number`

            Pixels from the left edge of the viewport.

            minimum: 0

          - `y: number`

            Pixels from the top edge of the viewport.

            minimum: 0

        - `BetaBrowserRefTarget object`

          An element on the page, identified by a reference from a prior `read_page` or
          `find` result. References are scoped to the tab that produced them and become
          stale after navigation or a major re-render.

      - `modifiers: optional string or null`

        Optional modifier key chord to hold for the duration of this action (e.g. "shift", "ctrl+shift", "cmd+alt").

      - `tab_id: optional string or null`

        Tab to act on. Defaults to the active tab when omitted.

    - `name: "left_click"`

    - `toolset_name: "browser"`

    - `caller: optional BetaToolUseCaller`

      Which party invoked the tool call: the model directly, or a server tool on its behalf.

  - `BetaBrowserRightClickToolUseBlock object`

    - `type: "tool_use"`

      default: tool_use

    - `id: string`

      pattern: ^[a-zA-Z0-9_-]+$

    - `input: BetaBrowserRightClickInput`

      Right-click at a viewport coordinate or on an element by reference.

      - `target: BetaBrowserClickTarget`

        Where to act: either a viewport coordinate or an element reference.

      - `modifiers: optional string or null`

        Optional modifier key chord to hold for the duration of this action (e.g. "shift", "ctrl+shift", "cmd+alt").

      - `tab_id: optional string or null`

        Tab to act on. Defaults to the active tab when omitted.

    - `name: "right_click"`

    - `toolset_name: "browser"`

    - `caller: optional BetaToolUseCaller`

      Which party invoked the tool call: the model directly, or a server tool on its behalf.

  - `BetaBrowserMiddleClickToolUseBlock object`

    - `type: "tool_use"`

      default: tool_use

    - `id: string`

      pattern: ^[a-zA-Z0-9_-]+$

    - `input: BetaBrowserMiddleClickInput`

      Middle-click at a viewport coordinate or on an element by reference.

      - `target: BetaBrowserClickTarget`

        Where to act: either a viewport coordinate or an element reference.

      - `modifiers: optional string or null`

        Optional modifier key chord to hold for the duration of this action (e.g. "shift", "ctrl+shift", "cmd+alt").

      - `tab_id: optional string or null`

        Tab to act on. Defaults to the active tab when omitted.

    - `name: "middle_click"`

    - `toolset_name: "browser"`

    - `caller: optional BetaToolUseCaller`

      Which party invoked the tool call: the model directly, or a server tool on its behalf.

  - `BetaBrowserDoubleClickToolUseBlock object`

    - `type: "tool_use"`

      default: tool_use

    - `id: string`

      pattern: ^[a-zA-Z0-9_-]+$

    - `input: BetaBrowserDoubleClickInput`

      Double left-click at a viewport coordinate or on an element by reference.

      - `target: BetaBrowserClickTarget`

        Where to act: either a viewport coordinate or an element reference.

      - `modifiers: optional string or null`

        Optional modifier key chord to hold for the duration of this action (e.g. "shift", "ctrl+shift", "cmd+alt").

      - `tab_id: optional string or null`

        Tab to act on. Defaults to the active tab when omitted.

    - `name: "double_click"`

    - `toolset_name: "browser"`

    - `caller: optional BetaToolUseCaller`

      Which party invoked the tool call: the model directly, or a server tool on its behalf.

  - `BetaBrowserTripleClickToolUseBlock object`

    - `type: "tool_use"`

      default: tool_use

    - `id: string`

      pattern: ^[a-zA-Z0-9_-]+$

    - `input: BetaBrowserTripleClickInput`

      Triple left-click at a viewport coordinate or on an element by reference
      (typically selects a line or paragraph).

      - `target: BetaBrowserClickTarget`

        Where to act: either a viewport coordinate or an element reference.

      - `modifiers: optional string or null`

        Optional modifier key chord to hold for the duration of this action (e.g. "shift", "ctrl+shift", "cmd+alt").

      - `tab_id: optional string or null`

        Tab to act on. Defaults to the active tab when omitted.

    - `name: "triple_click"`

    - `toolset_name: "browser"`

    - `caller: optional BetaToolUseCaller`

      Which party invoked the tool call: the model directly, or a server tool on its behalf.

  - `BetaBrowserHoverToolUseBlock object`

    - `type: "tool_use"`

      default: tool_use

    - `id: string`

      pattern: ^[a-zA-Z0-9_-]+$

    - `input: BetaBrowserHoverInput`

      Move the cursor to a coordinate or element without clicking.

      - `target: BetaBrowserClickTarget`

        Where to act: either a viewport coordinate or an element reference.

      - `tab_id: optional string or null`

        Tab to act on. Defaults to the active tab when omitted.

    - `name: "hover"`

    - `toolset_name: "browser"`

    - `caller: optional BetaToolUseCaller`

      Which party invoked the tool call: the model directly, or a server tool on its behalf.

  - `BetaBrowserLeftClickDragToolUseBlock object`

    - `type: "tool_use"`

      default: tool_use

    - `id: string`

      pattern: ^[a-zA-Z0-9_-]+$

    - `input: BetaBrowserLeftClickDragInput`

      Press at `from`, drag to `target`, release. Both must be coordinate targets.

      - `from: BetaBrowserCoordinateTarget`

        A point in the browser viewport, in viewport pixels (the same frame as a
        full-viewport screenshot).

      - `target: BetaBrowserCoordinateTarget`

        A point in the browser viewport, in viewport pixels (the same frame as a
        full-viewport screenshot).

      - `tab_id: optional string or null`

        Tab to act on. Defaults to the active tab when omitted.

    - `name: "left_click_drag"`

    - `toolset_name: "browser"`

    - `caller: optional BetaToolUseCaller`

      Which party invoked the tool call: the model directly, or a server tool on its behalf.

  - `BetaBrowserLeftMouseDownToolUseBlock object`

    - `type: "tool_use"`

      default: tool_use

    - `id: string`

      pattern: ^[a-zA-Z0-9_-]+$

    - `input: BetaBrowserLeftMouseDownInput`

      Press and hold the left mouse button at a viewport coordinate. Pair with
      left_mouse_up to perform a custom drag.

      - `target: BetaBrowserCoordinateTarget`

        A point in the browser viewport, in viewport pixels (the same frame as a
        full-viewport screenshot).

      - `tab_id: optional string or null`

        Tab to act on. Defaults to the active tab when omitted.

    - `name: "left_mouse_down"`

    - `toolset_name: "browser"`

    - `caller: optional BetaToolUseCaller`

      Which party invoked the tool call: the model directly, or a server tool on its behalf.

  - `BetaBrowserLeftMouseUpToolUseBlock object`

    - `type: "tool_use"`

      default: tool_use

    - `id: string`

      pattern: ^[a-zA-Z0-9_-]+$

    - `input: BetaBrowserLeftMouseUpInput`

      Release the left mouse button at a viewport coordinate.

      - `target: BetaBrowserCoordinateTarget`

        A point in the browser viewport, in viewport pixels (the same frame as a
        full-viewport screenshot).

      - `tab_id: optional string or null`

        Tab to act on. Defaults to the active tab when omitted.

    - `name: "left_mouse_up"`

    - `toolset_name: "browser"`

    - `caller: optional BetaToolUseCaller`

      Which party invoked the tool call: the model directly, or a server tool on its behalf.

  - `BetaBrowserMouseMoveToolUseBlock object`

    - `type: "tool_use"`

      default: tool_use

    - `id: string`

      pattern: ^[a-zA-Z0-9_-]+$

    - `input: BetaBrowserMouseMoveInput`

      Move the pointer to a viewport coordinate without clicking.

      - `target: BetaBrowserCoordinateTarget`

        A point in the browser viewport, in viewport pixels (the same frame as a
        full-viewport screenshot).

      - `tab_id: optional string or null`

        Tab to act on. Defaults to the active tab when omitted.

    - `name: "mouse_move"`

    - `toolset_name: "browser"`

    - `caller: optional BetaToolUseCaller`

      Which party invoked the tool call: the model directly, or a server tool on its behalf.

  - `BetaBrowserScrollToolUseBlock object`

    - `type: "tool_use"`

      default: tool_use

    - `id: string`

      pattern: ^[a-zA-Z0-9_-]+$

    - `input: BetaBrowserScrollInput`

      Scroll at a viewport position. `target` must be a coordinate target.

      - `scroll_direction: BetaBrowserScrollDirection`

        - `"up"`

        - `"down"`

        - `"left"`

        - `"right"`

      - `target: BetaBrowserCoordinateTarget`

        A point in the browser viewport, in viewport pixels (the same frame as a
        full-viewport screenshot).

      - `scroll_amount: optional number or null`

        Scroll-wheel notches (1–10). Default 3.

        minimum: 1, maximum: 10

      - `tab_id: optional string or null`

        Tab to act on. Defaults to the active tab when omitted.

    - `name: "scroll"`

    - `toolset_name: "browser"`

    - `caller: optional BetaToolUseCaller`

      Which party invoked the tool call: the model directly, or a server tool on its behalf.

  - `BetaBrowserTypeToolUseBlock object`

    - `type: "tool_use"`

      default: tool_use

    - `id: string`

      pattern: ^[a-zA-Z0-9_-]+$

    - `input: BetaBrowserTypeInput`

      Type a literal string at the current focus.

      - `text: string`

        The text to type.

      - `tab_id: optional string or null`

        Tab to act on. Defaults to the active tab when omitted.

    - `name: "type"`

    - `toolset_name: "browser"`

    - `caller: optional BetaToolUseCaller`

      Which party invoked the tool call: the model directly, or a server tool on its behalf.

  - `BetaBrowserKeyToolUseBlock object`

    - `type: "tool_use"`

      default: tool_use

    - `id: string`

      pattern: ^[a-zA-Z0-9_-]+$

    - `input: BetaBrowserKeyInput`

      Press a key or key chord. Use "+" to combine modifiers with a key (e.g. "ctrl+a",
      "cmd+shift+p") and space to sequence presses (e.g. "Backspace Backspace Delete").
      Common names like "Return", "Tab", "Escape", "BackSpace" are supported.

      - `text: string`

        The key, chord, or space-separated sequence to press.

      - `repeat: optional number or null`

        Number of times to repeat. Default 1.

        minimum: 1, maximum: 100

      - `tab_id: optional string or null`

        Tab to act on. Defaults to the active tab when omitted.

    - `name: "key"`

    - `toolset_name: "browser"`

    - `caller: optional BetaToolUseCaller`

      Which party invoked the tool call: the model directly, or a server tool on its behalf.

  - `BetaBrowserHoldKeyToolUseBlock object`

    - `type: "tool_use"`

      default: tool_use

    - `id: string`

      pattern: ^[a-zA-Z0-9_-]+$

    - `input: BetaBrowserHoldKeyInput`

      Hold a key or key chord down for a duration, then release it. Uses the same key
      names and "+" chord syntax as the key action.

      - `duration: number`

        Seconds to hold the key down (maximum 30).

        minimum: 0, maximum: 30

      - `text: string`

        The key or chord to hold.

      - `tab_id: optional string or null`

        Tab to act on. Defaults to the active tab when omitted.

    - `name: "hold_key"`

    - `toolset_name: "browser"`

    - `caller: optional BetaToolUseCaller`

      Which party invoked the tool call: the model directly, or a server tool on its behalf.

  - `BetaBrowserWaitToolUseBlock object`

    - `type: "tool_use"`

      default: tool_use

    - `id: string`

      pattern: ^[a-zA-Z0-9_-]+$

    - `input: BetaBrowserWaitInput`

      Pause for the given duration.

      - `duration: number`

        Seconds to wait (maximum 30).

        minimum: 0, maximum: 30

      - `tab_id: optional string or null`

        Tab to act on. Defaults to the active tab when omitted.

    - `name: "wait"`

    - `toolset_name: "browser"`

    - `caller: optional BetaToolUseCaller`

      Which party invoked the tool call: the model directly, or a server tool on its behalf.

  - `BetaBrowserJavaScriptExecToolUseBlock object`

    - `type: "tool_use"`

      default: tool_use

    - `id: string`

      pattern: ^[a-zA-Z0-9_-]+$

    - `input: BetaBrowserJavaScriptExecInput`

      Execute JavaScript in the page context and return the value of the last
      expression. The code runs with access to the DOM, `window`, and page variables.
      Write the expression you want evaluated — do NOT use `return`.

      - `text: string`

        JavaScript to execute in the page context.

      - `tab_id: optional string or null`

        Tab to act on. Defaults to the active tab when omitted.

    - `name: "javascript_exec"`

    - `toolset_name: "browser"`

    - `caller: optional BetaToolUseCaller`

      Which party invoked the tool call: the model directly, or a server tool on its behalf.

### Beta Browser Toolset 20260801

- `BetaBrowserToolset20260801 object`

  The browser toolset: a single `tools[]` entry (carrying no
  `name`) that declares the browser tool family. The model is served
  the family's tool with any members disabled via `configs` removed
  from its schema.

  - `type: "browser_toolset_20260801"`

  - `cache_control: optional BetaCacheControlEphemeral or null`

    Create a cache control breakpoint at this content block.

    - `type: "ephemeral"`

    - `ttl: optional "5m" or "1h"`

      The time-to-live for the cache control breakpoint.

      This may be one the following values:

      - `5m`: 5 minutes
      - `1h`: 1 hour

      Defaults to `5m`. See [prompt caching pricing](https://platform.claude.com/docs/en/build-with-claude/prompt-caching?sdk=http) for details.

      - `"5m"`

      - `"1h"`

  - `configs: optional BetaBrowserToolsetConfigs or null`

    Sparse per-member overrides, keyed by member name. Absent, null, and {} are equivalent; a member's defaults apply wherever its key is absent.

    - `type: optional BetaBrowserTypeConfig or null`

      `type`'s config overrides.

      - `defer_loading: optional boolean or null`

        Defer loading for this member. Must resolve to the same value on every enabled member of the toolset.

      - `enabled: optional boolean or null`

        Whether this member is offered to the model. Default is per member, per the toolset's documentation. A member whose enabled resolves false is withheld from the served schema.

    - `close_tab: optional BetaBrowserCloseTabConfig or null`

      `close_tab`'s config overrides.

      - `defer_loading: optional boolean or null`

        Defer loading for this member. Must resolve to the same value on every enabled member of the toolset.

      - `enabled: optional boolean or null`

        Whether this member is offered to the model. Default is per member, per the toolset's documentation. A member whose enabled resolves false is withheld from the served schema.

    - `double_click: optional BetaBrowserDoubleClickConfig or null`

      `double_click`'s config overrides.

      - `defer_loading: optional boolean or null`

        Defer loading for this member. Must resolve to the same value on every enabled member of the toolset.

      - `enabled: optional boolean or null`

        Whether this member is offered to the model. Default is per member, per the toolset's documentation. A member whose enabled resolves false is withheld from the served schema.

    - `file_upload: optional BetaBrowserFileUploadConfig or null`

      `file_upload`'s config overrides.

      - `defer_loading: optional boolean or null`

        Defer loading for this member. Must resolve to the same value on every enabled member of the toolset.

      - `enabled: optional boolean or null`

        Whether this member is offered to the model. Default is per member, per the toolset's documentation. A member whose enabled resolves false is withheld from the served schema.

    - `find: optional BetaBrowserFindConfig or null`

      `find`'s config overrides.

      - `defer_loading: optional boolean or null`

        Defer loading for this member. Must resolve to the same value on every enabled member of the toolset.

      - `enabled: optional boolean or null`

        Whether this member is offered to the model. Default is per member, per the toolset's documentation. A member whose enabled resolves false is withheld from the served schema.

    - `form_input: optional BetaBrowserFormInputConfig or null`

      `form_input`'s config overrides.

      - `defer_loading: optional boolean or null`

        Defer loading for this member. Must resolve to the same value on every enabled member of the toolset.

      - `enabled: optional boolean or null`

        Whether this member is offered to the model. Default is per member, per the toolset's documentation. A member whose enabled resolves false is withheld from the served schema.

    - `get_page_text: optional BetaBrowserGetPageTextConfig or null`

      `get_page_text`'s config overrides.

      - `defer_loading: optional boolean or null`

        Defer loading for this member. Must resolve to the same value on every enabled member of the toolset.

      - `enabled: optional boolean or null`

        Whether this member is offered to the model. Default is per member, per the toolset's documentation. A member whose enabled resolves false is withheld from the served schema.

    - `hold_key: optional BetaBrowserHoldKeyConfig or null`

      `hold_key`'s config overrides.

      - `defer_loading: optional boolean or null`

        Defer loading for this member. Must resolve to the same value on every enabled member of the toolset.

      - `enabled: optional boolean or null`

        Whether this member is offered to the model. Default is per member, per the toolset's documentation. A member whose enabled resolves false is withheld from the served schema.

    - `hover: optional BetaBrowserHoverConfig or null`

      `hover`'s config overrides.

      - `defer_loading: optional boolean or null`

        Defer loading for this member. Must resolve to the same value on every enabled member of the toolset.

      - `enabled: optional boolean or null`

        Whether this member is offered to the model. Default is per member, per the toolset's documentation. A member whose enabled resolves false is withheld from the served schema.

    - `javascript_exec: optional BetaBrowserJavaScriptExecConfig or null`

      `javascript_exec`'s config overrides.

      - `defer_loading: optional boolean or null`

        Defer loading for this member. Must resolve to the same value on every enabled member of the toolset.

      - `enabled: optional boolean or null`

        Whether this member is offered to the model. Default is per member, per the toolset's documentation. A member whose enabled resolves false is withheld from the served schema.

    - `key: optional BetaBrowserKeyConfig or null`

      `key`'s config overrides.

      - `defer_loading: optional boolean or null`

        Defer loading for this member. Must resolve to the same value on every enabled member of the toolset.

      - `enabled: optional boolean or null`

        Whether this member is offered to the model. Default is per member, per the toolset's documentation. A member whose enabled resolves false is withheld from the served schema.

    - `left_click: optional BetaBrowserLeftClickConfig or null`

      `left_click`'s config overrides.

      - `defer_loading: optional boolean or null`

        Defer loading for this member. Must resolve to the same value on every enabled member of the toolset.

      - `enabled: optional boolean or null`

        Whether this member is offered to the model. Default is per member, per the toolset's documentation. A member whose enabled resolves false is withheld from the served schema.

    - `left_click_drag: optional BetaBrowserLeftClickDragConfig or null`

      `left_click_drag`'s config overrides.

      - `defer_loading: optional boolean or null`

        Defer loading for this member. Must resolve to the same value on every enabled member of the toolset.

      - `enabled: optional boolean or null`

        Whether this member is offered to the model. Default is per member, per the toolset's documentation. A member whose enabled resolves false is withheld from the served schema.

    - `left_mouse_down: optional BetaBrowserLeftMouseDownConfig or null`

      `left_mouse_down`'s config overrides.

      - `defer_loading: optional boolean or null`

        Defer loading for this member. Must resolve to the same value on every enabled member of the toolset.

      - `enabled: optional boolean or null`

        Whether this member is offered to the model. Default is per member, per the toolset's documentation. A member whose enabled resolves false is withheld from the served schema.

    - `left_mouse_up: optional BetaBrowserLeftMouseUpConfig or null`

      `left_mouse_up`'s config overrides.

      - `defer_loading: optional boolean or null`

        Defer loading for this member. Must resolve to the same value on every enabled member of the toolset.

      - `enabled: optional boolean or null`

        Whether this member is offered to the model. Default is per member, per the toolset's documentation. A member whose enabled resolves false is withheld from the served schema.

    - `list_tabs: optional BetaBrowserListTabsConfig or null`

      `list_tabs`'s config overrides.

      - `defer_loading: optional boolean or null`

        Defer loading for this member. Must resolve to the same value on every enabled member of the toolset.

      - `enabled: optional boolean or null`

        Whether this member is offered to the model. Default is per member, per the toolset's documentation. A member whose enabled resolves false is withheld from the served schema.

    - `middle_click: optional BetaBrowserMiddleClickConfig or null`

      `middle_click`'s config overrides.

      - `defer_loading: optional boolean or null`

        Defer loading for this member. Must resolve to the same value on every enabled member of the toolset.

      - `enabled: optional boolean or null`

        Whether this member is offered to the model. Default is per member, per the toolset's documentation. A member whose enabled resolves false is withheld from the served schema.

    - `mouse_move: optional BetaBrowserMouseMoveConfig or null`

      `mouse_move`'s config overrides.

      - `defer_loading: optional boolean or null`

        Defer loading for this member. Must resolve to the same value on every enabled member of the toolset.

      - `enabled: optional boolean or null`

        Whether this member is offered to the model. Default is per member, per the toolset's documentation. A member whose enabled resolves false is withheld from the served schema.

    - `navigate: optional BetaBrowserNavigateConfig or null`

      `navigate`'s config overrides.

      - `defer_loading: optional boolean or null`

        Defer loading for this member. Must resolve to the same value on every enabled member of the toolset.

      - `enabled: optional boolean or null`

        Whether this member is offered to the model. Default is per member, per the toolset's documentation. A member whose enabled resolves false is withheld from the served schema.

    - `new_tab: optional BetaBrowserNewTabConfig or null`

      `new_tab`'s config overrides.

      - `defer_loading: optional boolean or null`

        Defer loading for this member. Must resolve to the same value on every enabled member of the toolset.

      - `enabled: optional boolean or null`

        Whether this member is offered to the model. Default is per member, per the toolset's documentation. A member whose enabled resolves false is withheld from the served schema.

    - `read_console: optional BetaBrowserReadConsoleConfig or null`

      `read_console`'s config overrides.

      - `defer_loading: optional boolean or null`

        Defer loading for this member. Must resolve to the same value on every enabled member of the toolset.

      - `enabled: optional boolean or null`

        Whether this member is offered to the model. Default is per member, per the toolset's documentation. A member whose enabled resolves false is withheld from the served schema.

    - `read_network: optional BetaBrowserReadNetworkConfig or null`

      `read_network`'s config overrides.

      - `defer_loading: optional boolean or null`

        Defer loading for this member. Must resolve to the same value on every enabled member of the toolset.

      - `enabled: optional boolean or null`

        Whether this member is offered to the model. Default is per member, per the toolset's documentation. A member whose enabled resolves false is withheld from the served schema.

    - `read_page: optional BetaBrowserReadPageConfig or null`

      `read_page`'s config overrides.

      - `defer_loading: optional boolean or null`

        Defer loading for this member. Must resolve to the same value on every enabled member of the toolset.

      - `enabled: optional boolean or null`

        Whether this member is offered to the model. Default is per member, per the toolset's documentation. A member whose enabled resolves false is withheld from the served schema.

    - `right_click: optional BetaBrowserRightClickConfig or null`

      `right_click`'s config overrides.

      - `defer_loading: optional boolean or null`

        Defer loading for this member. Must resolve to the same value on every enabled member of the toolset.

      - `enabled: optional boolean or null`

        Whether this member is offered to the model. Default is per member, per the toolset's documentation. A member whose enabled resolves false is withheld from the served schema.

    - `screenshot: optional BetaBrowserScreenshotConfig or null`

      `screenshot`'s config overrides.

      - `defer_loading: optional boolean or null`

        Defer loading for this member. Must resolve to the same value on every enabled member of the toolset.

      - `enabled: optional boolean or null`

        Whether this member is offered to the model. Default is per member, per the toolset's documentation. A member whose enabled resolves false is withheld from the served schema.

    - `scroll: optional BetaBrowserScrollConfig or null`

      `scroll`'s config overrides.

      - `defer_loading: optional boolean or null`

        Defer loading for this member. Must resolve to the same value on every enabled member of the toolset.

      - `enabled: optional boolean or null`

        Whether this member is offered to the model. Default is per member, per the toolset's documentation. A member whose enabled resolves false is withheld from the served schema.

    - `scroll_to: optional BetaBrowserScrollToConfig or null`

      `scroll_to`'s config overrides.

      - `defer_loading: optional boolean or null`

        Defer loading for this member. Must resolve to the same value on every enabled member of the toolset.

      - `enabled: optional boolean or null`

        Whether this member is offered to the model. Default is per member, per the toolset's documentation. A member whose enabled resolves false is withheld from the served schema.

    - `switch_tab: optional BetaBrowserSwitchTabConfig or null`

      `switch_tab`'s config overrides.

      - `defer_loading: optional boolean or null`

        Defer loading for this member. Must resolve to the same value on every enabled member of the toolset.

      - `enabled: optional boolean or null`

        Whether this member is offered to the model. Default is per member, per the toolset's documentation. A member whose enabled resolves false is withheld from the served schema.

    - `triple_click: optional BetaBrowserTripleClickConfig or null`

      `triple_click`'s config overrides.

      - `defer_loading: optional boolean or null`

        Defer loading for this member. Must resolve to the same value on every enabled member of the toolset.

      - `enabled: optional boolean or null`

        Whether this member is offered to the model. Default is per member, per the toolset's documentation. A member whose enabled resolves false is withheld from the served schema.

    - `wait: optional BetaBrowserWaitConfig or null`

      `wait`'s config overrides.

      - `defer_loading: optional boolean or null`

        Defer loading for this member. Must resolve to the same value on every enabled member of the toolset.

      - `enabled: optional boolean or null`

        Whether this member is offered to the model. Default is per member, per the toolset's documentation. A member whose enabled resolves false is withheld from the served schema.

    - `zoom: optional BetaBrowserZoomConfig or null`

      `zoom`'s config overrides.

      - `defer_loading: optional boolean or null`

        Defer loading for this member. Must resolve to the same value on every enabled member of the toolset.

      - `enabled: optional boolean or null`

        Whether this member is offered to the model. Default is per member, per the toolset's documentation. A member whose enabled resolves false is withheld from the served schema.

### Beta Browser Toolset Configs

- `BetaBrowserToolsetConfigs object`

  Per-member configuration for `browser_toolset_20260801`: one
  optional field per member tool, keyed by the member name — the same
  name the member's `tool_use` blocks carry. Every member is an
  accepted key, and a member's defaults apply wherever its key is
  absent. Unknown keys are rejected: the field set is this toolset
  version's complete member set.

  - `type: optional BetaBrowserTypeConfig or null`

    `type`'s config overrides.

    - `defer_loading: optional boolean or null`

      Defer loading for this member. Must resolve to the same value on every enabled member of the toolset.

    - `enabled: optional boolean or null`

      Whether this member is offered to the model. Default is per member, per the toolset's documentation. A member whose enabled resolves false is withheld from the served schema.

  - `close_tab: optional BetaBrowserCloseTabConfig or null`

    `close_tab`'s config overrides.

    - `defer_loading: optional boolean or null`

      Defer loading for this member. Must resolve to the same value on every enabled member of the toolset.

    - `enabled: optional boolean or null`

      Whether this member is offered to the model. Default is per member, per the toolset's documentation. A member whose enabled resolves false is withheld from the served schema.

  - `double_click: optional BetaBrowserDoubleClickConfig or null`

    `double_click`'s config overrides.

    - `defer_loading: optional boolean or null`

      Defer loading for this member. Must resolve to the same value on every enabled member of the toolset.

    - `enabled: optional boolean or null`

      Whether this member is offered to the model. Default is per member, per the toolset's documentation. A member whose enabled resolves false is withheld from the served schema.

  - `file_upload: optional BetaBrowserFileUploadConfig or null`

    `file_upload`'s config overrides.

    - `defer_loading: optional boolean or null`

      Defer loading for this member. Must resolve to the same value on every enabled member of the toolset.

    - `enabled: optional boolean or null`

      Whether this member is offered to the model. Default is per member, per the toolset's documentation. A member whose enabled resolves false is withheld from the served schema.

  - `find: optional BetaBrowserFindConfig or null`

    `find`'s config overrides.

    - `defer_loading: optional boolean or null`

      Defer loading for this member. Must resolve to the same value on every enabled member of the toolset.

    - `enabled: optional boolean or null`

      Whether this member is offered to the model. Default is per member, per the toolset's documentation. A member whose enabled resolves false is withheld from the served schema.

  - `form_input: optional BetaBrowserFormInputConfig or null`

    `form_input`'s config overrides.

    - `defer_loading: optional boolean or null`

      Defer loading for this member. Must resolve to the same value on every enabled member of the toolset.

    - `enabled: optional boolean or null`

      Whether this member is offered to the model. Default is per member, per the toolset's documentation. A member whose enabled resolves false is withheld from the served schema.

  - `get_page_text: optional BetaBrowserGetPageTextConfig or null`

    `get_page_text`'s config overrides.

    - `defer_loading: optional boolean or null`

      Defer loading for this member. Must resolve to the same value on every enabled member of the toolset.

    - `enabled: optional boolean or null`

      Whether this member is offered to the model. Default is per member, per the toolset's documentation. A member whose enabled resolves false is withheld from the served schema.

  - `hold_key: optional BetaBrowserHoldKeyConfig or null`

    `hold_key`'s config overrides.

    - `defer_loading: optional boolean or null`

      Defer loading for this member. Must resolve to the same value on every enabled member of the toolset.

    - `enabled: optional boolean or null`

      Whether this member is offered to the model. Default is per member, per the toolset's documentation. A member whose enabled resolves false is withheld from the served schema.

  - `hover: optional BetaBrowserHoverConfig or null`

    `hover`'s config overrides.

    - `defer_loading: optional boolean or null`

      Defer loading for this member. Must resolve to the same value on every enabled member of the toolset.

    - `enabled: optional boolean or null`

      Whether this member is offered to the model. Default is per member, per the toolset's documentation. A member whose enabled resolves false is withheld from the served schema.

  - `javascript_exec: optional BetaBrowserJavaScriptExecConfig or null`

    `javascript_exec`'s config overrides.

    - `defer_loading: optional boolean or null`

      Defer loading for this member. Must resolve to the same value on every enabled member of the toolset.

    - `enabled: optional boolean or null`

      Whether this member is offered to the model. Default is per member, per the toolset's documentation. A member whose enabled resolves false is withheld from the served schema.

  - `key: optional BetaBrowserKeyConfig or null`

    `key`'s config overrides.

    - `defer_loading: optional boolean or null`

      Defer loading for this member. Must resolve to the same value on every enabled member of the toolset.

    - `enabled: optional boolean or null`

      Whether this member is offered to the model. Default is per member, per the toolset's documentation. A member whose enabled resolves false is withheld from the served schema.

  - `left_click: optional BetaBrowserLeftClickConfig or null`

    `left_click`'s config overrides.

    - `defer_loading: optional boolean or null`

      Defer loading for this member. Must resolve to the same value on every enabled member of the toolset.

    - `enabled: optional boolean or null`

      Whether this member is offered to the model. Default is per member, per the toolset's documentation. A member whose enabled resolves false is withheld from the served schema.

  - `left_click_drag: optional BetaBrowserLeftClickDragConfig or null`

    `left_click_drag`'s config overrides.

    - `defer_loading: optional boolean or null`

      Defer loading for this member. Must resolve to the same value on every enabled member of the toolset.

    - `enabled: optional boolean or null`

      Whether this member is offered to the model. Default is per member, per the toolset's documentation. A member whose enabled resolves false is withheld from the served schema.

  - `left_mouse_down: optional BetaBrowserLeftMouseDownConfig or null`

    `left_mouse_down`'s config overrides.

    - `defer_loading: optional boolean or null`

      Defer loading for this member. Must resolve to the same value on every enabled member of the toolset.

    - `enabled: optional boolean or null`

      Whether this member is offered to the model. Default is per member, per the toolset's documentation. A member whose enabled resolves false is withheld from the served schema.

  - `left_mouse_up: optional BetaBrowserLeftMouseUpConfig or null`

    `left_mouse_up`'s config overrides.

    - `defer_loading: optional boolean or null`

      Defer loading for this member. Must resolve to the same value on every enabled member of the toolset.

    - `enabled: optional boolean or null`

      Whether this member is offered to the model. Default is per member, per the toolset's documentation. A member whose enabled resolves false is withheld from the served schema.

  - `list_tabs: optional BetaBrowserListTabsConfig or null`

    `list_tabs`'s config overrides.

    - `defer_loading: optional boolean or null`

      Defer loading for this member. Must resolve to the same value on every enabled member of the toolset.

    - `enabled: optional boolean or null`

      Whether this member is offered to the model. Default is per member, per the toolset's documentation. A member whose enabled resolves false is withheld from the served schema.

  - `middle_click: optional BetaBrowserMiddleClickConfig or null`

    `middle_click`'s config overrides.

    - `defer_loading: optional boolean or null`

      Defer loading for this member. Must resolve to the same value on every enabled member of the toolset.

    - `enabled: optional boolean or null`

      Whether this member is offered to the model. Default is per member, per the toolset's documentation. A member whose enabled resolves false is withheld from the served schema.

  - `mouse_move: optional BetaBrowserMouseMoveConfig or null`

    `mouse_move`'s config overrides.

    - `defer_loading: optional boolean or null`

      Defer loading for this member. Must resolve to the same value on every enabled member of the toolset.

    - `enabled: optional boolean or null`

      Whether this member is offered to the model. Default is per member, per the toolset's documentation. A member whose enabled resolves false is withheld from the served schema.

  - `navigate: optional BetaBrowserNavigateConfig or null`

    `navigate`'s config overrides.

    - `defer_loading: optional boolean or null`

      Defer loading for this member. Must resolve to the same value on every enabled member of the toolset.

    - `enabled: optional boolean or null`

      Whether this member is offered to the model. Default is per member, per the toolset's documentation. A member whose enabled resolves false is withheld from the served schema.

  - `new_tab: optional BetaBrowserNewTabConfig or null`

    `new_tab`'s config overrides.

    - `defer_loading: optional boolean or null`

      Defer loading for this member. Must resolve to the same value on every enabled member of the toolset.

    - `enabled: optional boolean or null`

      Whether this member is offered to the model. Default is per member, per the toolset's documentation. A member whose enabled resolves false is withheld from the served schema.

  - `read_console: optional BetaBrowserReadConsoleConfig or null`

    `read_console`'s config overrides.

    - `defer_loading: optional boolean or null`

      Defer loading for this member. Must resolve to the same value on every enabled member of the toolset.

    - `enabled: optional boolean or null`

      Whether this member is offered to the model. Default is per member, per the toolset's documentation. A member whose enabled resolves false is withheld from the served schema.

  - `read_network: optional BetaBrowserReadNetworkConfig or null`

    `read_network`'s config overrides.

    - `defer_loading: optional boolean or null`

      Defer loading for this member. Must resolve to the same value on every enabled member of the toolset.

    - `enabled: optional boolean or null`

      Whether this member is offered to the model. Default is per member, per the toolset's documentation. A member whose enabled resolves false is withheld from the served schema.

  - `read_page: optional BetaBrowserReadPageConfig or null`

    `read_page`'s config overrides.

    - `defer_loading: optional boolean or null`

      Defer loading for this member. Must resolve to the same value on every enabled member of the toolset.

    - `enabled: optional boolean or null`

      Whether this member is offered to the model. Default is per member, per the toolset's documentation. A member whose enabled resolves false is withheld from the served schema.

  - `right_click: optional BetaBrowserRightClickConfig or null`

    `right_click`'s config overrides.

    - `defer_loading: optional boolean or null`

      Defer loading for this member. Must resolve to the same value on every enabled member of the toolset.

    - `enabled: optional boolean or null`

      Whether this member is offered to the model. Default is per member, per the toolset's documentation. A member whose enabled resolves false is withheld from the served schema.

  - `screenshot: optional BetaBrowserScreenshotConfig or null`

    `screenshot`'s config overrides.

    - `defer_loading: optional boolean or null`

      Defer loading for this member. Must resolve to the same value on every enabled member of the toolset.

    - `enabled: optional boolean or null`

      Whether this member is offered to the model. Default is per member, per the toolset's documentation. A member whose enabled resolves false is withheld from the served schema.

  - `scroll: optional BetaBrowserScrollConfig or null`

    `scroll`'s config overrides.

    - `defer_loading: optional boolean or null`

      Defer loading for this member. Must resolve to the same value on every enabled member of the toolset.

    - `enabled: optional boolean or null`

      Whether this member is offered to the model. Default is per member, per the toolset's documentation. A member whose enabled resolves false is withheld from the served schema.

  - `scroll_to: optional BetaBrowserScrollToConfig or null`

    `scroll_to`'s config overrides.

    - `defer_loading: optional boolean or null`

      Defer loading for this member. Must resolve to the same value on every enabled member of the toolset.

    - `enabled: optional boolean or null`

      Whether this member is offered to the model. Default is per member, per the toolset's documentation. A member whose enabled resolves false is withheld from the served schema.

  - `switch_tab: optional BetaBrowserSwitchTabConfig or null`

    `switch_tab`'s config overrides.

    - `defer_loading: optional boolean or null`

      Defer loading for this member. Must resolve to the same value on every enabled member of the toolset.

    - `enabled: optional boolean or null`

      Whether this member is offered to the model. Default is per member, per the toolset's documentation. A member whose enabled resolves false is withheld from the served schema.

  - `triple_click: optional BetaBrowserTripleClickConfig or null`

    `triple_click`'s config overrides.

    - `defer_loading: optional boolean or null`

      Defer loading for this member. Must resolve to the same value on every enabled member of the toolset.

    - `enabled: optional boolean or null`

      Whether this member is offered to the model. Default is per member, per the toolset's documentation. A member whose enabled resolves false is withheld from the served schema.

  - `wait: optional BetaBrowserWaitConfig or null`

    `wait`'s config overrides.

    - `defer_loading: optional boolean or null`

      Defer loading for this member. Must resolve to the same value on every enabled member of the toolset.

    - `enabled: optional boolean or null`

      Whether this member is offered to the model. Default is per member, per the toolset's documentation. A member whose enabled resolves false is withheld from the served schema.

  - `zoom: optional BetaBrowserZoomConfig or null`

    `zoom`'s config overrides.

    - `defer_loading: optional boolean or null`

      Defer loading for this member. Must resolve to the same value on every enabled member of the toolset.

    - `enabled: optional boolean or null`

      Whether this member is offered to the model. Default is per member, per the toolset's documentation. A member whose enabled resolves false is withheld from the served schema.

### Beta Browser Triple Click Config

- `BetaBrowserTripleClickConfig object`

  `triple_click`'s config overrides.

  - `defer_loading: optional boolean or null`

    Defer loading for this member. Must resolve to the same value on every enabled member of the toolset.

  - `enabled: optional boolean or null`

    Whether this member is offered to the model. Default is per member, per the toolset's documentation. A member whose enabled resolves false is withheld from the served schema.

### Beta Browser Triple Click Input

- `BetaBrowserTripleClickInput object`

  Triple left-click at a viewport coordinate or on an element by reference
  (typically selects a line or paragraph).

  - `target: BetaBrowserClickTarget`

    Where to act: either a viewport coordinate or an element reference.

    - `BetaBrowserCoordinateTarget object`

      A point in the browser viewport, in viewport pixels (the same frame as a
      full-viewport screenshot).

      - `type: "coordinate"`

      - `x: number`

        Pixels from the left edge of the viewport.

        minimum: 0

      - `y: number`

        Pixels from the top edge of the viewport.

        minimum: 0

    - `BetaBrowserRefTarget object`

      An element on the page, identified by a reference from a prior `read_page` or
      `find` result. References are scoped to the tab that produced them and become
      stale after navigation or a major re-render.

      - `type: "ref"`

      - `ref: string`

        An element reference (e.g. "ref_7") returned by a prior `read_page` or `find` result.

  - `modifiers: optional string or null`

    Optional modifier key chord to hold for the duration of this action (e.g. "shift", "ctrl+shift", "cmd+alt").

  - `tab_id: optional string or null`

    Tab to act on. Defaults to the active tab when omitted.

### Beta Browser Triple Click Tool Use Block

- `BetaBrowserTripleClickToolUseBlock object`

  - `type: "tool_use"`

    default: tool_use

  - `id: string`

    pattern: ^[a-zA-Z0-9_-]+$

  - `input: BetaBrowserTripleClickInput`

    Triple left-click at a viewport coordinate or on an element by reference
    (typically selects a line or paragraph).

    - `target: BetaBrowserClickTarget`

      Where to act: either a viewport coordinate or an element reference.

      - `BetaBrowserCoordinateTarget object`

        A point in the browser viewport, in viewport pixels (the same frame as a
        full-viewport screenshot).

        - `type: "coordinate"`

        - `x: number`

          Pixels from the left edge of the viewport.

          minimum: 0

        - `y: number`

          Pixels from the top edge of the viewport.

          minimum: 0

      - `BetaBrowserRefTarget object`

        An element on the page, identified by a reference from a prior `read_page` or
        `find` result. References are scoped to the tab that produced them and become
        stale after navigation or a major re-render.

        - `type: "ref"`

        - `ref: string`

          An element reference (e.g. "ref_7") returned by a prior `read_page` or `find` result.

    - `modifiers: optional string or null`

      Optional modifier key chord to hold for the duration of this action (e.g. "shift", "ctrl+shift", "cmd+alt").

    - `tab_id: optional string or null`

      Tab to act on. Defaults to the active tab when omitted.

  - `name: "triple_click"`

  - `toolset_name: "browser"`

  - `caller: optional BetaToolUseCaller`

    Which party invoked the tool call: the model directly, or a server tool on its behalf.

    - `BetaDirectCaller object`

      Tool invocation directly from the model.

      - `type: "direct"`

    - `BetaServerToolCaller object`

      Tool invocation generated by a server-side tool.

      - `type: "code_execution_20250825"`

      - `tool_id: string`

        pattern: ^srvtoolu_[a-zA-Z0-9_]+$

    - `BetaServerToolCaller20260120 object`

      - `type: "code_execution_20260120"`

      - `tool_id: string`

        pattern: ^srvtoolu_[a-zA-Z0-9_]+$

### Beta Browser Type Config

- `BetaBrowserTypeConfig object`

  `type`'s config overrides.

  - `defer_loading: optional boolean or null`

    Defer loading for this member. Must resolve to the same value on every enabled member of the toolset.

  - `enabled: optional boolean or null`

    Whether this member is offered to the model. Default is per member, per the toolset's documentation. A member whose enabled resolves false is withheld from the served schema.

### Beta Browser Type Input

- `BetaBrowserTypeInput object`

  Type a literal string at the current focus.

  - `text: string`

    The text to type.

  - `tab_id: optional string or null`

    Tab to act on. Defaults to the active tab when omitted.

### Beta Browser Type Tool Use Block

- `BetaBrowserTypeToolUseBlock object`

  - `type: "tool_use"`

    default: tool_use

  - `id: string`

    pattern: ^[a-zA-Z0-9_-]+$

  - `input: BetaBrowserTypeInput`

    Type a literal string at the current focus.

    - `text: string`

      The text to type.

    - `tab_id: optional string or null`

      Tab to act on. Defaults to the active tab when omitted.

  - `name: "type"`

  - `toolset_name: "browser"`

  - `caller: optional BetaToolUseCaller`

    Which party invoked the tool call: the model directly, or a server tool on its behalf.

    - `BetaDirectCaller object`

      Tool invocation directly from the model.

      - `type: "direct"`

    - `BetaServerToolCaller object`

      Tool invocation generated by a server-side tool.

      - `type: "code_execution_20250825"`

      - `tool_id: string`

        pattern: ^srvtoolu_[a-zA-Z0-9_]+$

    - `BetaServerToolCaller20260120 object`

      - `type: "code_execution_20260120"`

      - `tool_id: string`

        pattern: ^srvtoolu_[a-zA-Z0-9_]+$

### Beta Browser Wait Config

- `BetaBrowserWaitConfig object`

  `wait`'s config overrides.

  - `defer_loading: optional boolean or null`

    Defer loading for this member. Must resolve to the same value on every enabled member of the toolset.

  - `enabled: optional boolean or null`

    Whether this member is offered to the model. Default is per member, per the toolset's documentation. A member whose enabled resolves false is withheld from the served schema.

### Beta Browser Wait Input

- `BetaBrowserWaitInput object`

  Pause for the given duration.

  - `duration: number`

    Seconds to wait (maximum 30).

    minimum: 0, maximum: 30

  - `tab_id: optional string or null`

    Tab to act on. Defaults to the active tab when omitted.

### Beta Browser Wait Tool Use Block

- `BetaBrowserWaitToolUseBlock object`

  - `type: "tool_use"`

    default: tool_use

  - `id: string`

    pattern: ^[a-zA-Z0-9_-]+$

  - `input: BetaBrowserWaitInput`

    Pause for the given duration.

    - `duration: number`

      Seconds to wait (maximum 30).

      minimum: 0, maximum: 30

    - `tab_id: optional string or null`

      Tab to act on. Defaults to the active tab when omitted.

  - `name: "wait"`

  - `toolset_name: "browser"`

  - `caller: optional BetaToolUseCaller`

    Which party invoked the tool call: the model directly, or a server tool on its behalf.

    - `BetaDirectCaller object`

      Tool invocation directly from the model.

      - `type: "direct"`

    - `BetaServerToolCaller object`

      Tool invocation generated by a server-side tool.

      - `type: "code_execution_20250825"`

      - `tool_id: string`

        pattern: ^srvtoolu_[a-zA-Z0-9_]+$

    - `BetaServerToolCaller20260120 object`

      - `type: "code_execution_20260120"`

      - `tool_id: string`

        pattern: ^srvtoolu_[a-zA-Z0-9_]+$

### Beta Browser Zoom Config

- `BetaBrowserZoomConfig object`

  `zoom`'s config overrides.

  - `defer_loading: optional boolean or null`

    Defer loading for this member. Must resolve to the same value on every enabled member of the toolset.

  - `enabled: optional boolean or null`

    Whether this member is offered to the model. Default is per member, per the toolset's documentation. A member whose enabled resolves false is withheld from the served schema.

### Beta Browser Zoom Input

- `BetaBrowserZoomInput object`

  Return a cropped screenshot of the given viewport region, scaled up for closer
  inspection — useful for small icons, buttons, or text. Coordinates are in the
  same viewport-pixel space as a full screenshot.

  - `region: array of number`

    [x0, y0, x1, y1] in viewport pixels.

    minItems: 4, maxItems: 4

  - `tab_id: optional string or null`

    Tab to act on. Defaults to the active tab when omitted.

### Beta Browser Zoom Tool Use Block

- `BetaBrowserZoomToolUseBlock object`

  - `type: "tool_use"`

    default: tool_use

  - `id: string`

    pattern: ^[a-zA-Z0-9_-]+$

  - `input: BetaBrowserZoomInput`

    Return a cropped screenshot of the given viewport region, scaled up for closer
    inspection — useful for small icons, buttons, or text. Coordinates are in the
    same viewport-pixel space as a full screenshot.

    - `region: array of number`

      [x0, y0, x1, y1] in viewport pixels.

      minItems: 4, maxItems: 4

    - `tab_id: optional string or null`

      Tab to act on. Defaults to the active tab when omitted.

  - `name: "zoom"`

  - `toolset_name: "browser"`

  - `caller: optional BetaToolUseCaller`

    Which party invoked the tool call: the model directly, or a server tool on its behalf.

    - `BetaDirectCaller object`

      Tool invocation directly from the model.

      - `type: "direct"`

    - `BetaServerToolCaller object`

      Tool invocation generated by a server-side tool.

      - `type: "code_execution_20250825"`

      - `tool_id: string`

        pattern: ^srvtoolu_[a-zA-Z0-9_]+$

    - `BetaServerToolCaller20260120 object`

      - `type: "code_execution_20260120"`

      - `tool_id: string`

        pattern: ^srvtoolu_[a-zA-Z0-9_]+$

### Beta Cache Control Ephemeral

- `BetaCacheControlEphemeral object`

  - `type: "ephemeral"`

  - `ttl: optional "5m" or "1h"`

    The time-to-live for the cache control breakpoint.

    This may be one the following values:

    - `5m`: 5 minutes
    - `1h`: 1 hour

    Defaults to `5m`. See [prompt caching pricing](https://platform.claude.com/docs/en/build-with-claude/prompt-caching?sdk=http) for details.

    - `"5m"`

    - `"1h"`

### Beta Cache Creation

- `BetaCacheCreation object`

  - `ephemeral_1h_input_tokens: number`

    The number of input tokens used to create the 1 hour cache entry.

    default: 0, minimum: 0

  - `ephemeral_5m_input_tokens: number`

    The number of input tokens used to create the 5 minute cache entry.

    default: 0, minimum: 0

### Beta Cache Miss Messages Changed

- `BetaCacheMissMessagesChanged object`

  A `cache_miss_reason` for a request whose `messages` differ from the previous request's in an earlier entry, instead of only having entries appended. The `model`, `system`, and `tools` match.

  See the [cache diagnostics guide](https://platform.claude.com/docs/en/build-with-claude/cache-diagnostics?sdk=http#cache-miss-reason-types) to learn what to change for each reason.

  - `type: "messages_changed"`

    default: messages_changed

  - `cache_missed_input_tokens: number`

    Approximate number of input tokens that would have been read from cache had the prefix matched the previous request.

### Beta Cache Miss Model Changed

- `BetaCacheMissModelChanged object`

  A `cache_miss_reason` for a request whose `model` or `speed` differs from the previous request's.

  See the [cache diagnostics guide](https://platform.claude.com/docs/en/build-with-claude/cache-diagnostics?sdk=http#cache-miss-reason-types) to learn what to change for each reason.

  - `type: "model_changed"`

    default: model_changed

  - `cache_missed_input_tokens: number`

    Approximate number of input tokens that would have been read from cache had the prefix matched the previous request.

### Beta Cache Miss Previous Message Not Found

- `BetaCacheMissPreviousMessageNotFound object`

  A `cache_miss_reason` for when the API doesn't have a stored record of the request that `diagnostics.previous_message_id` references.

  This doesn't mean that this request changed.

  See the [cache diagnostics guide](https://platform.claude.com/docs/en/build-with-claude/cache-diagnostics?sdk=http#cache-miss-reason-types) to learn what to change for each reason.

  - `type: "previous_message_not_found"`

    default: previous_message_not_found

### Beta Cache Miss Reason

- `BetaCacheMissReason = BetaCacheMissModelChanged or BetaCacheMissSystemChanged or BetaCacheMissToolsChanged or 3 more`

  - `BetaCacheMissModelChanged object`

    A `cache_miss_reason` for a request whose `model` or `speed` differs from the previous request's.

    See the [cache diagnostics guide](https://platform.claude.com/docs/en/build-with-claude/cache-diagnostics?sdk=http#cache-miss-reason-types) to learn what to change for each reason.

    - `type: "model_changed"`

      default: model_changed

    - `cache_missed_input_tokens: number`

      Approximate number of input tokens that would have been read from cache had the prefix matched the previous request.

  - `BetaCacheMissSystemChanged object`

    A `cache_miss_reason` for a request whose `system` differs from the previous request's.

    See the [cache diagnostics guide](https://platform.claude.com/docs/en/build-with-claude/cache-diagnostics?sdk=http#cache-miss-reason-types) to learn what to change for each reason.

    - `type: "system_changed"`

      default: system_changed

    - `cache_missed_input_tokens: number`

      Approximate number of input tokens that would have been read from cache had the prefix matched the previous request.

  - `BetaCacheMissToolsChanged object`

    A `cache_miss_reason` for a request whose `tools` differ from the previous request's, for example because tools were added, removed, or reordered.

    See the [cache diagnostics guide](https://platform.claude.com/docs/en/build-with-claude/cache-diagnostics?sdk=http#cache-miss-reason-types) to learn what to change for each reason.

    - `type: "tools_changed"`

      default: tools_changed

    - `cache_missed_input_tokens: number`

      Approximate number of input tokens that would have been read from cache had the prefix matched the previous request.

  - `BetaCacheMissMessagesChanged object`

    A `cache_miss_reason` for a request whose `messages` differ from the previous request's in an earlier entry, instead of only having entries appended. The `model`, `system`, and `tools` match.

    See the [cache diagnostics guide](https://platform.claude.com/docs/en/build-with-claude/cache-diagnostics?sdk=http#cache-miss-reason-types) to learn what to change for each reason.

    - `type: "messages_changed"`

      default: messages_changed

    - `cache_missed_input_tokens: number`

      Approximate number of input tokens that would have been read from cache had the prefix matched the previous request.

  - `BetaCacheMissPreviousMessageNotFound object`

    A `cache_miss_reason` for when the API doesn't have a stored record of the request that `diagnostics.previous_message_id` references.

    This doesn't mean that this request changed.

    See the [cache diagnostics guide](https://platform.claude.com/docs/en/build-with-claude/cache-diagnostics?sdk=http#cache-miss-reason-types) to learn what to change for each reason.

    - `type: "previous_message_not_found"`

      default: previous_message_not_found

  - `BetaCacheMissUnavailable object`

    A `cache_miss_reason` for when the API can't give a diagnosis. The request itself was processed normally.

    This includes a request whose `model`, `system`, and `tools` match the previous request's but whose other prompt-affecting parameters, such as `thinking` or `tool_choice`, differ.

    See the [cache diagnostics guide](https://platform.claude.com/docs/en/build-with-claude/cache-diagnostics?sdk=http#cache-miss-reason-types) to learn what to change for each reason.

    - `type: "unavailable"`

      default: unavailable

### Beta Cache Miss System Changed

- `BetaCacheMissSystemChanged object`

  A `cache_miss_reason` for a request whose `system` differs from the previous request's.

  See the [cache diagnostics guide](https://platform.claude.com/docs/en/build-with-claude/cache-diagnostics?sdk=http#cache-miss-reason-types) to learn what to change for each reason.

  - `type: "system_changed"`

    default: system_changed

  - `cache_missed_input_tokens: number`

    Approximate number of input tokens that would have been read from cache had the prefix matched the previous request.

### Beta Cache Miss Tools Changed

- `BetaCacheMissToolsChanged object`

  A `cache_miss_reason` for a request whose `tools` differ from the previous request's, for example because tools were added, removed, or reordered.

  See the [cache diagnostics guide](https://platform.claude.com/docs/en/build-with-claude/cache-diagnostics?sdk=http#cache-miss-reason-types) to learn what to change for each reason.

  - `type: "tools_changed"`

    default: tools_changed

  - `cache_missed_input_tokens: number`

    Approximate number of input tokens that would have been read from cache had the prefix matched the previous request.

### Beta Cache Miss Unavailable

- `BetaCacheMissUnavailable object`

  A `cache_miss_reason` for when the API can't give a diagnosis. The request itself was processed normally.

  This includes a request whose `model`, `system`, and `tools` match the previous request's but whose other prompt-affecting parameters, such as `thinking` or `tool_choice`, differ.

  See the [cache diagnostics guide](https://platform.claude.com/docs/en/build-with-claude/cache-diagnostics?sdk=http#cache-miss-reason-types) to learn what to change for each reason.

  - `type: "unavailable"`

    default: unavailable

### Beta Citation Char Location

- `BetaCitationCharLocation object`

  - `type: "char_location"`

    default: char_location

  - `cited_text: string`

  - `document_index: number`

    minimum: 0

  - `document_title: string or null`

  - `end_char_index: number`

  - `file_id: string or null`

  - `start_char_index: number`

    minimum: 0

### Beta Citation Char Location Param

- `BetaCitationCharLocationParam object`

  - `type: "char_location"`

  - `cited_text: string`

  - `document_index: number`

    minimum: 0

  - `document_title: string or null`

    minLength: 1, maxLength: 500

  - `end_char_index: number`

  - `start_char_index: number`

    minimum: 0

### Beta Citation Config

- `BetaCitationConfig object`

  - `enabled: boolean`

    default: false

### Beta Citation Content Block Location

- `BetaCitationContentBlockLocation object`

  - `type: "content_block_location"`

    default: content_block_location

  - `cited_text: string`

    The full text of the cited block range, concatenated.

    Always equals the contents of `content[start_block_index:end_block_index]` joined together. The text block is the minimal citable unit; this field is never a substring of a single block. Not counted toward output tokens, and not counted toward input tokens when sent back in subsequent turns.

  - `document_index: number`

    minimum: 0

  - `document_title: string or null`

  - `end_block_index: number`

    Exclusive 0-based end index of the cited block range in the source's `content` array.

    Always greater than `start_block_index`; a single-block citation has `end_block_index = start_block_index + 1`.

  - `file_id: string or null`

  - `start_block_index: number`

    0-based index of the first cited block in the source's `content` array.

    minimum: 0

### Beta Citation Content Block Location Param

- `BetaCitationContentBlockLocationParam object`

  - `type: "content_block_location"`

  - `cited_text: string`

    The full text of the cited block range, concatenated.

    Always equals the contents of `content[start_block_index:end_block_index]` joined together. The text block is the minimal citable unit; this field is never a substring of a single block. Not counted toward output tokens, and not counted toward input tokens when sent back in subsequent turns.

  - `document_index: number`

    minimum: 0

  - `document_title: string or null`

    minLength: 1, maxLength: 500

  - `end_block_index: number`

    Exclusive 0-based end index of the cited block range in the source's `content` array.

    Always greater than `start_block_index`; a single-block citation has `end_block_index = start_block_index + 1`.

  - `start_block_index: number`

    0-based index of the first cited block in the source's `content` array.

    minimum: 0

### Beta Citation Page Location

- `BetaCitationPageLocation object`

  - `type: "page_location"`

    default: page_location

  - `cited_text: string`

  - `document_index: number`

    minimum: 0

  - `document_title: string or null`

  - `end_page_number: number`

  - `file_id: string or null`

  - `start_page_number: number`

    minimum: 1

### Beta Citation Page Location Param

- `BetaCitationPageLocationParam object`

  - `type: "page_location"`

  - `cited_text: string`

  - `document_index: number`

    minimum: 0

  - `document_title: string or null`

    minLength: 1, maxLength: 500

  - `end_page_number: number`

  - `start_page_number: number`

    minimum: 1

### Beta Citation Search Result Location

- `BetaCitationSearchResultLocation object`

  - `type: "search_result_location"`

    default: search_result_location

  - `cited_text: string`

    The full text of the cited block range, concatenated.

    Always equals the contents of `content[start_block_index:end_block_index]` joined together. The text block is the minimal citable unit; this field is never a substring of a single block. Not counted toward output tokens, and not counted toward input tokens when sent back in subsequent turns.

  - `end_block_index: number`

    Exclusive 0-based end index of the cited block range in the source's `content` array.

    Always greater than `start_block_index`; a single-block citation has `end_block_index = start_block_index + 1`.

  - `search_result_index: number`

    0-based index of the cited search result among all `search_result` content blocks in the request, in the order they appear across messages and tool results.

    Counted separately from `document_index`; server-side web search results are not included in this count.

    minimum: 0

  - `source: string`

  - `start_block_index: number`

    0-based index of the first cited block in the source's `content` array.

    minimum: 0

  - `title: string or null`

### Beta Citation Search Result Location Param

- `BetaCitationSearchResultLocationParam object`

  - `type: "search_result_location"`

  - `cited_text: string`

    The full text of the cited block range, concatenated.

    Always equals the contents of `content[start_block_index:end_block_index]` joined together. The text block is the minimal citable unit; this field is never a substring of a single block. Not counted toward output tokens, and not counted toward input tokens when sent back in subsequent turns.

  - `end_block_index: number`

    Exclusive 0-based end index of the cited block range in the source's `content` array.

    Always greater than `start_block_index`; a single-block citation has `end_block_index = start_block_index + 1`.

  - `search_result_index: number`

    0-based index of the cited search result among all `search_result` content blocks in the request, in the order they appear across messages and tool results.

    Counted separately from `document_index`; server-side web search results are not included in this count.

    minimum: 0

  - `source: string`

  - `start_block_index: number`

    0-based index of the first cited block in the source's `content` array.

    minimum: 0

  - `title: string or null`

### Beta Citation Web Search Result Location Param

- `BetaCitationWebSearchResultLocationParam object`

  - `type: "web_search_result_location"`

  - `cited_text: string`

  - `encrypted_index: string`

  - `title: string or null`

    minLength: 1, maxLength: 512

  - `url: string`

    minLength: 1

### Beta Citations Config Param

- `BetaCitationsConfigParam object`

  - `enabled: optional boolean`

### Beta Citations Delta

- `BetaCitationsDelta object`

  - `type: "citations_delta"`

    default: citations_delta

  - `citation: BetaCitationCharLocation or BetaCitationPageLocation or BetaCitationContentBlockLocation or 2 more`

    - `BetaCitationCharLocation object`

      - `type: "char_location"`

        default: char_location

      - `cited_text: string`

      - `document_index: number`

        minimum: 0

      - `document_title: string or null`

      - `end_char_index: number`

      - `file_id: string or null`

      - `start_char_index: number`

        minimum: 0

    - `BetaCitationPageLocation object`

      - `type: "page_location"`

        default: page_location

      - `cited_text: string`

      - `document_index: number`

        minimum: 0

      - `document_title: string or null`

      - `end_page_number: number`

      - `file_id: string or null`

      - `start_page_number: number`

        minimum: 1

    - `BetaCitationContentBlockLocation object`

      - `type: "content_block_location"`

        default: content_block_location

      - `cited_text: string`

        The full text of the cited block range, concatenated.

        Always equals the contents of `content[start_block_index:end_block_index]` joined together. The text block is the minimal citable unit; this field is never a substring of a single block. Not counted toward output tokens, and not counted toward input tokens when sent back in subsequent turns.

      - `document_index: number`

        minimum: 0

      - `document_title: string or null`

      - `end_block_index: number`

        Exclusive 0-based end index of the cited block range in the source's `content` array.

        Always greater than `start_block_index`; a single-block citation has `end_block_index = start_block_index + 1`.

      - `file_id: string or null`

      - `start_block_index: number`

        0-based index of the first cited block in the source's `content` array.

        minimum: 0

    - `BetaCitationsWebSearchResultLocation object`

      - `type: "web_search_result_location"`

        default: web_search_result_location

      - `cited_text: string`

      - `encrypted_index: string`

      - `title: string or null`

        maxLength: 512

      - `url: string`

    - `BetaCitationSearchResultLocation object`

      - `type: "search_result_location"`

        default: search_result_location

      - `cited_text: string`

        The full text of the cited block range, concatenated.

        Always equals the contents of `content[start_block_index:end_block_index]` joined together. The text block is the minimal citable unit; this field is never a substring of a single block. Not counted toward output tokens, and not counted toward input tokens when sent back in subsequent turns.

      - `end_block_index: number`

        Exclusive 0-based end index of the cited block range in the source's `content` array.

        Always greater than `start_block_index`; a single-block citation has `end_block_index = start_block_index + 1`.

      - `search_result_index: number`

        0-based index of the cited search result among all `search_result` content blocks in the request, in the order they appear across messages and tool results.

        Counted separately from `document_index`; server-side web search results are not included in this count.

        minimum: 0

      - `source: string`

      - `start_block_index: number`

        0-based index of the first cited block in the source's `content` array.

        minimum: 0

      - `title: string or null`

### Beta Citations Web Search Result Location

- `BetaCitationsWebSearchResultLocation object`

  - `type: "web_search_result_location"`

    default: web_search_result_location

  - `cited_text: string`

  - `encrypted_index: string`

  - `title: string or null`

    maxLength: 512

  - `url: string`

### Beta Clear Thinking 20251015 Edit

- `BetaClearThinking20251015Edit object`

  - `type: "clear_thinking_20251015"`

  - `keep: optional BetaThinkingTurns or BetaAllThinkingTurns or "all"`

    Number of most recent assistant turns to keep thinking blocks for. Older turns will have their thinking blocks removed.

    - `BetaThinkingTurns object`

      - `type: "thinking_turns"`

      - `value: number`

        minimum: 1

    - `BetaAllThinkingTurns object`

      - `type: "all"`

    - `"all"`

### Beta Clear Thinking 20251015 Edit Response

- `BetaClearThinking20251015EditResponse object`

  - `type: "clear_thinking_20251015"`

    The type of context management edit applied.

    default: clear_thinking_20251015

  - `cleared_input_tokens: number`

    Number of input tokens cleared by this edit.

    minimum: 0

  - `cleared_thinking_turns: number`

    Number of thinking turns that were cleared.

    minimum: 0

### Beta Clear Tool Uses 20250919 Edit

- `BetaClearToolUses20250919Edit object`

  - `type: "clear_tool_uses_20250919"`

  - `clear_at_least: optional BetaInputTokensClearAtLeast or null`

    Minimum number of tokens that must be cleared when triggered. Context will only be modified if at least this many tokens can be removed.

    - `type: "input_tokens"`

    - `value: number`

      minimum: 0

  - `clear_tool_inputs: optional boolean or array of string or null`

    Whether to clear all tool inputs (bool) or specific tool inputs to clear (list)

    - `boolean`

    - `array of string`

  - `exclude_tools: optional array of string or null`

    Tool names whose uses are preserved from clearing

  - `keep: optional BetaToolUsesKeep`

    Number of tool uses to retain in the conversation

    - `type: "tool_uses"`

    - `value: number`

      minimum: 0

  - `trigger: optional BetaInputTokensTrigger or BetaToolUsesTrigger`

    Condition that triggers the context management strategy

    - `BetaInputTokensTrigger object`

      - `type: "input_tokens"`

      - `value: number`

        minimum: 1

    - `BetaToolUsesTrigger object`

      - `type: "tool_uses"`

      - `value: number`

        minimum: 1

### Beta Clear Tool Uses 20250919 Edit Response

- `BetaClearToolUses20250919EditResponse object`

  - `type: "clear_tool_uses_20250919"`

    The type of context management edit applied.

    default: clear_tool_uses_20250919

  - `cleared_input_tokens: number`

    Number of input tokens cleared by this edit.

    minimum: 0

  - `cleared_tool_uses: number`

    Number of tool uses that were cleared.

    minimum: 0

### Beta Code Execution Output Block

- `BetaCodeExecutionOutputBlock object`

  - `type: "code_execution_output"`

    default: code_execution_output

  - `file_id: string`

### Beta Code Execution Output Block Param

- `BetaCodeExecutionOutputBlockParam object`

  - `type: "code_execution_output"`

  - `file_id: string`

### Beta Code Execution Result Block

- `BetaCodeExecutionResultBlock object`

  - `type: "code_execution_result"`

    default: code_execution_result

  - `content: array of BetaCodeExecutionOutputBlock`

    - `type: "code_execution_output"`

      default: code_execution_output

    - `file_id: string`

  - `return_code: number`

  - `stderr: string`

  - `stdout: string`

### Beta Code Execution Result Block Param

- `BetaCodeExecutionResultBlockParam object`

  - `type: "code_execution_result"`

  - `content: array of BetaCodeExecutionOutputBlockParam`

    - `type: "code_execution_output"`

    - `file_id: string`

  - `return_code: number`

  - `stderr: string`

  - `stdout: string`

### Beta Code Execution Tool 20250522

- `BetaCodeExecutionTool20250522 object`

  - `type: "code_execution_20250522"`

  - `name: "code_execution"`

    Name of the tool.

    This is how the tool will be called by the model and in `tool_use` blocks.

  - `allowed_callers: optional array of "direct" or "code_execution_20250825" or "code_execution_20260120" or "code_execution_20260521"`

    - `"direct"`

    - `"code_execution_20250825"`

    - `"code_execution_20260120"`

    - `"code_execution_20260521"`

  - `cache_control: optional BetaCacheControlEphemeral or null`

    Create a cache control breakpoint at this content block.

    - `type: "ephemeral"`

    - `ttl: optional "5m" or "1h"`

      The time-to-live for the cache control breakpoint.

      This may be one the following values:

      - `5m`: 5 minutes
      - `1h`: 1 hour

      Defaults to `5m`. See [prompt caching pricing](https://platform.claude.com/docs/en/build-with-claude/prompt-caching?sdk=http) for details.

      - `"5m"`

      - `"1h"`

  - `defer_loading: optional boolean`

    If true, tool will not be included in initial system prompt. Only loaded when returned via tool_reference from tool search.

  - `strict: optional boolean`

    When true, guarantees schema validation on tool names and inputs

### Beta Code Execution Tool 20250825

- `BetaCodeExecutionTool20250825 object`

  - `type: "code_execution_20250825"`

  - `name: "code_execution"`

    Name of the tool.

    This is how the tool will be called by the model and in `tool_use` blocks.

  - `allowed_callers: optional array of "direct" or "code_execution_20250825" or "code_execution_20260120" or "code_execution_20260521"`

    - `"direct"`

    - `"code_execution_20250825"`

    - `"code_execution_20260120"`

    - `"code_execution_20260521"`

  - `cache_control: optional BetaCacheControlEphemeral or null`

    Create a cache control breakpoint at this content block.

    - `type: "ephemeral"`

    - `ttl: optional "5m" or "1h"`

      The time-to-live for the cache control breakpoint.

      This may be one the following values:

      - `5m`: 5 minutes
      - `1h`: 1 hour

      Defaults to `5m`. See [prompt caching pricing](https://platform.claude.com/docs/en/build-with-claude/prompt-caching?sdk=http) for details.

      - `"5m"`

      - `"1h"`

  - `defer_loading: optional boolean`

    If true, tool will not be included in initial system prompt. Only loaded when returned via tool_reference from tool search.

  - `strict: optional boolean`

    When true, guarantees schema validation on tool names and inputs

### Beta Code Execution Tool 20260120

- `BetaCodeExecutionTool20260120 object`

  A `tools` entry for the code execution tool, version `code_execution_20260120`. It adds REPL state persistence to version `code_execution_20250825`.

  REPL state persistence applies with programmatic tool calling. With it, the Python interpreter state, such as variable bindings, persists across requests that reuse the container.

  See the [code execution tool guide](https://platform.claude.com/docs/en/agents-and-tools/tool-use/code-execution-tool?sdk=http#tool-versions) to learn what each tool version adds.

  - `type: "code_execution_20260120"`

  - `name: "code_execution"`

    Name of the tool.

    This is how the tool will be called by the model and in `tool_use` blocks.

  - `allowed_callers: optional array of "direct" or "code_execution_20250825" or "code_execution_20260120" or "code_execution_20260521"`

    - `"direct"`

    - `"code_execution_20250825"`

    - `"code_execution_20260120"`

    - `"code_execution_20260521"`

  - `cache_control: optional BetaCacheControlEphemeral or null`

    Create a cache control breakpoint at this content block.

    - `type: "ephemeral"`

    - `ttl: optional "5m" or "1h"`

      The time-to-live for the cache control breakpoint.

      This may be one the following values:

      - `5m`: 5 minutes
      - `1h`: 1 hour

      Defaults to `5m`. See [prompt caching pricing](https://platform.claude.com/docs/en/build-with-claude/prompt-caching?sdk=http) for details.

      - `"5m"`

      - `"1h"`

  - `defer_loading: optional boolean`

    If true, tool will not be included in initial system prompt. Only loaded when returned via tool_reference from tool search.

  - `strict: optional boolean`

    When true, guarantees schema validation on tool names and inputs

### Beta Code Execution Tool 20260521

- `BetaCodeExecutionTool20260521 object`

  Code execution tool with REPL state persistence.

  - `type: "code_execution_20260521"`

  - `name: "code_execution"`

    Name of the tool.

    This is how the tool will be called by the model and in `tool_use` blocks.

  - `allowed_callers: optional array of "direct" or "code_execution_20250825" or "code_execution_20260120" or "code_execution_20260521"`

    - `"direct"`

    - `"code_execution_20250825"`

    - `"code_execution_20260120"`

    - `"code_execution_20260521"`

  - `cache_control: optional BetaCacheControlEphemeral or null`

    Create a cache control breakpoint at this content block.

    - `type: "ephemeral"`

    - `ttl: optional "5m" or "1h"`

      The time-to-live for the cache control breakpoint.

      This may be one the following values:

      - `5m`: 5 minutes
      - `1h`: 1 hour

      Defaults to `5m`. See [prompt caching pricing](https://platform.claude.com/docs/en/build-with-claude/prompt-caching?sdk=http) for details.

      - `"5m"`

      - `"1h"`

  - `defer_loading: optional boolean`

    If true, tool will not be included in initial system prompt. Only loaded when returned via tool_reference from tool search.

  - `strict: optional boolean`

    When true, guarantees schema validation on tool names and inputs

### Beta Code Execution Tool Result Block

- `BetaCodeExecutionToolResultBlock object`

  - `type: "code_execution_tool_result"`

    default: code_execution_tool_result

  - `content: BetaCodeExecutionToolResultBlockContent`

    - `BetaCodeExecutionToolResultErrorObject object`

      - `type: "code_execution_tool_result_error"`

        default: code_execution_tool_result_error

      - `error_code: BetaCodeExecutionToolResultErrorCode`

        - `"invalid_tool_input"`

        - `"unavailable"`

        - `"too_many_requests"`

        - `"execution_time_exceeded"`

    - `BetaCodeExecutionResultBlock object`

      - `type: "code_execution_result"`

        default: code_execution_result

      - `content: array of BetaCodeExecutionOutputBlock`

        - `type: "code_execution_output"`

          default: code_execution_output

        - `file_id: string`

      - `return_code: number`

      - `stderr: string`

      - `stdout: string`

    - `BetaEncryptedCodeExecutionResultBlock object`

      The output and exit code of Python code that Claude ran with the code execution tool, with standard output in encrypted form.

      The API returns this block in place of `code_execution_result` when the code called the web search tool.

      See the [programmatic tool calling guide](https://platform.claude.com/docs/en/agents-and-tools/tool-use/programmatic-tool-calling?sdk=http) to learn more about programmatic tool calling.

      - `type: "encrypted_code_execution_result"`

        default: encrypted_code_execution_result

      - `content: array of BetaCodeExecutionOutputBlock`

        - `type: "code_execution_output"`

          default: code_execution_output

        - `file_id: string`

      - `encrypted_stdout: string`

      - `return_code: number`

      - `stderr: string`

  - `tool_use_id: string`

    pattern: ^srvtoolu_[a-zA-Z0-9_]+$

### Beta Code Execution Tool Result Block Content

- `BetaCodeExecutionToolResultBlockContent = BetaCodeExecutionToolResultErrorObject or BetaCodeExecutionResultBlock or BetaEncryptedCodeExecutionResultBlock`

  - `BetaCodeExecutionToolResultErrorObject object`

    - `type: "code_execution_tool_result_error"`

      default: code_execution_tool_result_error

    - `error_code: BetaCodeExecutionToolResultErrorCode`

      - `"invalid_tool_input"`

      - `"unavailable"`

      - `"too_many_requests"`

      - `"execution_time_exceeded"`

  - `BetaCodeExecutionResultBlock object`

    - `type: "code_execution_result"`

      default: code_execution_result

    - `content: array of BetaCodeExecutionOutputBlock`

      - `type: "code_execution_output"`

        default: code_execution_output

      - `file_id: string`

    - `return_code: number`

    - `stderr: string`

    - `stdout: string`

  - `BetaEncryptedCodeExecutionResultBlock object`

    The output and exit code of Python code that Claude ran with the code execution tool, with standard output in encrypted form.

    The API returns this block in place of `code_execution_result` when the code called the web search tool.

    See the [programmatic tool calling guide](https://platform.claude.com/docs/en/agents-and-tools/tool-use/programmatic-tool-calling?sdk=http) to learn more about programmatic tool calling.

    - `type: "encrypted_code_execution_result"`

      default: encrypted_code_execution_result

    - `content: array of BetaCodeExecutionOutputBlock`

      - `type: "code_execution_output"`

        default: code_execution_output

      - `file_id: string`

    - `encrypted_stdout: string`

    - `return_code: number`

    - `stderr: string`

### Beta Code Execution Tool Result Block Param

- `BetaCodeExecutionToolResultBlockParam object`

  - `type: "code_execution_tool_result"`

  - `content: BetaCodeExecutionToolResultBlockParamContent`

    - `BetaCodeExecutionToolResultErrorParam object`

      - `type: "code_execution_tool_result_error"`

      - `error_code: BetaCodeExecutionToolResultErrorCode`

        - `"invalid_tool_input"`

        - `"unavailable"`

        - `"too_many_requests"`

        - `"execution_time_exceeded"`

    - `BetaCodeExecutionResultBlockParam object`

      - `type: "code_execution_result"`

      - `content: array of BetaCodeExecutionOutputBlockParam`

        - `type: "code_execution_output"`

        - `file_id: string`

      - `return_code: number`

      - `stderr: string`

      - `stdout: string`

    - `BetaEncryptedCodeExecutionResultBlockParam object`

      The output and exit code of Python code that Claude ran with the code execution tool, with standard output in encrypted form, sent back in a later request.

      - `type: "encrypted_code_execution_result"`

      - `content: array of BetaCodeExecutionOutputBlockParam`

        - `type: "code_execution_output"`

        - `file_id: string`

      - `encrypted_stdout: string`

      - `return_code: number`

      - `stderr: string`

  - `tool_use_id: string`

    pattern: ^srvtoolu_[a-zA-Z0-9_]+$

  - `cache_control: optional BetaCacheControlEphemeral or null`

    Create a cache control breakpoint at this content block.

    - `type: "ephemeral"`

    - `ttl: optional "5m" or "1h"`

      The time-to-live for the cache control breakpoint.

      This may be one the following values:

      - `5m`: 5 minutes
      - `1h`: 1 hour

      Defaults to `5m`. See [prompt caching pricing](https://platform.claude.com/docs/en/build-with-claude/prompt-caching?sdk=http) for details.

      - `"5m"`

      - `"1h"`

### Beta Code Execution Tool Result Block Param Content

- `BetaCodeExecutionToolResultBlockParamContent = BetaCodeExecutionToolResultErrorParam or BetaCodeExecutionResultBlockParam or BetaEncryptedCodeExecutionResultBlockParam`

  - `BetaCodeExecutionToolResultErrorParam object`

    - `type: "code_execution_tool_result_error"`

    - `error_code: BetaCodeExecutionToolResultErrorCode`

      - `"invalid_tool_input"`

      - `"unavailable"`

      - `"too_many_requests"`

      - `"execution_time_exceeded"`

  - `BetaCodeExecutionResultBlockParam object`

    - `type: "code_execution_result"`

    - `content: array of BetaCodeExecutionOutputBlockParam`

      - `type: "code_execution_output"`

      - `file_id: string`

    - `return_code: number`

    - `stderr: string`

    - `stdout: string`

  - `BetaEncryptedCodeExecutionResultBlockParam object`

    The output and exit code of Python code that Claude ran with the code execution tool, with standard output in encrypted form, sent back in a later request.

    - `type: "encrypted_code_execution_result"`

    - `content: array of BetaCodeExecutionOutputBlockParam`

      - `type: "code_execution_output"`

      - `file_id: string`

    - `encrypted_stdout: string`

    - `return_code: number`

    - `stderr: string`

### Beta Code Execution Tool Result Error Code

- `BetaCodeExecutionToolResultErrorCode = "invalid_tool_input" or "unavailable" or "too_many_requests" or "execution_time_exceeded"`

  - `"invalid_tool_input"`

  - `"unavailable"`

  - `"too_many_requests"`

  - `"execution_time_exceeded"`

### Beta Code Execution Tool Result Error Object

- `BetaCodeExecutionToolResultErrorObject object`

  - `type: "code_execution_tool_result_error"`

    default: code_execution_tool_result_error

  - `error_code: BetaCodeExecutionToolResultErrorCode`

    - `"invalid_tool_input"`

    - `"unavailable"`

    - `"too_many_requests"`

    - `"execution_time_exceeded"`

### Beta Code Execution Tool Result Error Param

- `BetaCodeExecutionToolResultErrorParam object`

  - `type: "code_execution_tool_result_error"`

  - `error_code: BetaCodeExecutionToolResultErrorCode`

    - `"invalid_tool_input"`

    - `"unavailable"`

    - `"too_many_requests"`

    - `"execution_time_exceeded"`

### Beta Compact 20260112 Edit

- `BetaCompact20260112Edit object`

  Automatically compact older context when reaching the configured trigger threshold.

  - `type: "compact_20260112"`

  - `instructions: optional string or null`

    Additional instructions for summarization.

  - `pause_after_compaction: optional boolean`

    Whether to pause after compaction and return the compaction block to the user.

  - `trigger: optional BetaInputTokensTrigger or null`

    When to trigger compaction. Defaults to 150000 input tokens.

    - `type: "input_tokens"`

    - `value: number`

      minimum: 1

### Beta Compaction Block

- `BetaCompactionBlock object`

  A summary that stands in for the messages it summarizes.

  A block that carries a `signature` (the compact-2026-09-04 beta) never has
  null content. A block without a `signature` has null content when no
  summary was produced. A block with null content can be sent back as
  returned, and the server ignores it.

  - `type: "compaction"`

    default: compaction

  - `content: string or null`

    The summary text, or null when no summary was produced. Never null on a block that carries a `signature`.

  - `encrypted_content: string or null`

    Opaque metadata from prior compaction, to be round-tripped verbatim

  - `signature: optional string or null`

    Signature over the summary, to be sent back with the block verbatim

  - `tool_changes: optional array of BetaResponseToolAdditionBlock or BetaResponseToolRemovalBlock or null`

    Under compact-2026-09-04, the `tool_addition` and `tool_removal` blocks that take the request's `tools` to the tool set in effect when the summarized messages end. Absent, never `[]`, when those messages held no tool block or the server did not record the changes. The request's `tools` then apply after the summary, and a caller that still needs the changes sends them itself in a `role: "system"` message after the block. Send the block back unchanged. `null` and `[]` sent back mean absent.

    - `BetaResponseToolAdditionBlock object`

      An entry of a `compaction` block's `tool_changes`: a tool the
      compacted range made available, as a reference to a `tools` entry or
      MCP toolset, or as the tool definition in effect at the end of the
      range, by value. Send it back unchanged.

      - `type: "tool_addition"`

        default: tool_addition

      - `tool: BetaResponseToolChangeToolReference or BetaResponseToolChangeMCPToolReference or BetaResponseToolChangeMCPToolsetReference or BetaToolChangeToolDefinition`

        The tool made available: a reference to a `tools` entry or MCP toolset, or a `tool_definition` carrying the definition by value.

        - `BetaResponseToolChangeToolReference object`

          Reference to a single tool, by the name the model uses to call it, as
          a `compaction` block's `tool_changes` entry reports it: a tool
          declared in `tools` or defined by an earlier `tool_addition` block.
          Send it back unchanged with the block.

          - `type: "tool_reference"`

            default: tool_reference

          - `name: string`

        - `BetaResponseToolChangeMCPToolReference object`

          Reference to a single MCP tool, by its server and its name on that
          server, as a `compaction` block's `tool_changes` entry reports it.
          Send it back unchanged with the block.

          - `type: "mcp_tool_reference"`

            default: mcp_tool_reference

          - `name: string`

          - `server_name: string`

        - `BetaResponseToolChangeMCPToolsetReference object`

          Reference to every tool in the named MCP server's toolset, as a
          `compaction` block's `tool_changes` entry reports it. Send it back
          unchanged with the block.

          - `type: "mcp_toolset_reference"`

            default: mcp_toolset_reference

          - `server_name: string`

        - `BetaToolChangeToolDefinition object`

          A tool defined by value, as a `compaction` block's `tool_changes` entry
          reports it: `definition` is the tool's definition as it was sent, in the
          form of a `tools` entry, without `cache_control`. Send it back unchanged
          with the block.

          - `type: "tool_definition"`

            default: tool_definition

          - `definition: BetaResponseToolUnion`

            - `BetaResponseTool object`

              A custom tool definition, as sent.

              - `type: optional "custom" or null`

              - `input_schema: BetaResponseToolInputSchema`

                [JSON schema](https://json-schema.org/draft/2020-12) for this tool's input.

                This defines the shape of the `input` that your tool accepts and that the model will produce.

                - `type: "object"`

                - `properties: optional map[unknown] or null`

                - `required: optional array of string or null`

              - `name: string`

                Name of the tool.

                This is how the tool will be called by the model and in `tool_use` blocks.

                minLength: 1, maxLength: 128, pattern: ^[a-zA-Z0-9_-]{1,128}$

              - `allowed_callers: optional array of "direct" or "code_execution_20250825" or "code_execution_20260120" or "code_execution_20260521"`

                - `"direct"`

                - `"code_execution_20250825"`

                - `"code_execution_20260120"`

                - `"code_execution_20260521"`

              - `defer_loading: optional boolean`

                If true, tool will not be included in initial system prompt. Only loaded when returned via tool_reference from tool search.

              - `description: optional string`

                Description of what this tool does.

                Tool descriptions should be as detailed as possible. The more information that the model has about what the tool is and how to use it, the better it will perform. You can use natural language descriptions to reinforce important aspects of the tool input JSON schema.

              - `eager_input_streaming: optional boolean or null`

                Enable eager input streaming for this tool. When true, tool input parameters will be streamed incrementally as they are generated, and types will be inferred on-the-fly rather than buffering the full JSON output. When false, streaming is disabled for this tool even if the fine-grained-tool-streaming beta is active. When null (default), uses the default behavior based on beta headers.

              - `input_examples: optional array of map[unknown]`

              - `strict: optional boolean`

                When true, guarantees schema validation on tool names and inputs

            - `BetaToolBash20241022 object`

              - `type: "bash_20241022"`

              - `name: "bash"`

                Name of the tool.

                This is how the tool will be called by the model and in `tool_use` blocks.

              - `allowed_callers: optional array of "direct" or "code_execution_20250825" or "code_execution_20260120" or "code_execution_20260521"`

                - `"direct"`

                - `"code_execution_20250825"`

                - `"code_execution_20260120"`

                - `"code_execution_20260521"`

              - `cache_control: optional BetaCacheControlEphemeral or null`

                Create a cache control breakpoint at this content block.

                - `type: "ephemeral"`

                - `ttl: optional "5m" or "1h"`

                  The time-to-live for the cache control breakpoint.

                  This may be one the following values:

                  - `5m`: 5 minutes
                  - `1h`: 1 hour

                  Defaults to `5m`. See [prompt caching pricing](https://platform.claude.com/docs/en/build-with-claude/prompt-caching?sdk=http) for details.

                  - `"5m"`

                  - `"1h"`

              - `defer_loading: optional boolean`

                If true, tool will not be included in initial system prompt. Only loaded when returned via tool_reference from tool search.

              - `input_examples: optional array of map[unknown]`

              - `strict: optional boolean`

                When true, guarantees schema validation on tool names and inputs

            - `BetaToolBash20250124 object`

              - `type: "bash_20250124"`

              - `name: "bash"`

                Name of the tool.

                This is how the tool will be called by the model and in `tool_use` blocks.

              - `allowed_callers: optional array of "direct" or "code_execution_20250825" or "code_execution_20260120" or "code_execution_20260521"`

                - `"direct"`

                - `"code_execution_20250825"`

                - `"code_execution_20260120"`

                - `"code_execution_20260521"`

              - `cache_control: optional BetaCacheControlEphemeral or null`

                Create a cache control breakpoint at this content block.

              - `defer_loading: optional boolean`

                If true, tool will not be included in initial system prompt. Only loaded when returned via tool_reference from tool search.

              - `input_examples: optional array of map[unknown]`

              - `strict: optional boolean`

                When true, guarantees schema validation on tool names and inputs

            - `BetaCodeExecutionTool20250522 object`

              - `type: "code_execution_20250522"`

              - `name: "code_execution"`

                Name of the tool.

                This is how the tool will be called by the model and in `tool_use` blocks.

              - `allowed_callers: optional array of "direct" or "code_execution_20250825" or "code_execution_20260120" or "code_execution_20260521"`

                - `"direct"`

                - `"code_execution_20250825"`

                - `"code_execution_20260120"`

                - `"code_execution_20260521"`

              - `cache_control: optional BetaCacheControlEphemeral or null`

                Create a cache control breakpoint at this content block.

              - `defer_loading: optional boolean`

                If true, tool will not be included in initial system prompt. Only loaded when returned via tool_reference from tool search.

              - `strict: optional boolean`

                When true, guarantees schema validation on tool names and inputs

            - `BetaCodeExecutionTool20250825 object`

              - `type: "code_execution_20250825"`

              - `name: "code_execution"`

                Name of the tool.

                This is how the tool will be called by the model and in `tool_use` blocks.

              - `allowed_callers: optional array of "direct" or "code_execution_20250825" or "code_execution_20260120" or "code_execution_20260521"`

                - `"direct"`

                - `"code_execution_20250825"`

                - `"code_execution_20260120"`

                - `"code_execution_20260521"`

              - `cache_control: optional BetaCacheControlEphemeral or null`

                Create a cache control breakpoint at this content block.

              - `defer_loading: optional boolean`

                If true, tool will not be included in initial system prompt. Only loaded when returned via tool_reference from tool search.

              - `strict: optional boolean`

                When true, guarantees schema validation on tool names and inputs

            - `BetaCodeExecutionTool20260120 object`

              A `tools` entry for the code execution tool, version `code_execution_20260120`. It adds REPL state persistence to version `code_execution_20250825`.

              REPL state persistence applies with programmatic tool calling. With it, the Python interpreter state, such as variable bindings, persists across requests that reuse the container.

              See the [code execution tool guide](https://platform.claude.com/docs/en/agents-and-tools/tool-use/code-execution-tool?sdk=http#tool-versions) to learn what each tool version adds.

              - `type: "code_execution_20260120"`

              - `name: "code_execution"`

                Name of the tool.

                This is how the tool will be called by the model and in `tool_use` blocks.

              - `allowed_callers: optional array of "direct" or "code_execution_20250825" or "code_execution_20260120" or "code_execution_20260521"`

                - `"direct"`

                - `"code_execution_20250825"`

                - `"code_execution_20260120"`

                - `"code_execution_20260521"`

              - `cache_control: optional BetaCacheControlEphemeral or null`

                Create a cache control breakpoint at this content block.

              - `defer_loading: optional boolean`

                If true, tool will not be included in initial system prompt. Only loaded when returned via tool_reference from tool search.

              - `strict: optional boolean`

                When true, guarantees schema validation on tool names and inputs

            - `BetaCodeExecutionTool20260521 object`

              Code execution tool with REPL state persistence.

              - `type: "code_execution_20260521"`

              - `name: "code_execution"`

                Name of the tool.

                This is how the tool will be called by the model and in `tool_use` blocks.

              - `allowed_callers: optional array of "direct" or "code_execution_20250825" or "code_execution_20260120" or "code_execution_20260521"`

                - `"direct"`

                - `"code_execution_20250825"`

                - `"code_execution_20260120"`

                - `"code_execution_20260521"`

              - `cache_control: optional BetaCacheControlEphemeral or null`

                Create a cache control breakpoint at this content block.

              - `defer_loading: optional boolean`

                If true, tool will not be included in initial system prompt. Only loaded when returned via tool_reference from tool search.

              - `strict: optional boolean`

                When true, guarantees schema validation on tool names and inputs

            - `BetaBrowserToolset20260801 object`

              The browser toolset: a single `tools[]` entry (carrying no
              `name`) that declares the browser tool family. The model is served
              the family's tool with any members disabled via `configs` removed
              from its schema.

              - `type: "browser_toolset_20260801"`

              - `cache_control: optional BetaCacheControlEphemeral or null`

                Create a cache control breakpoint at this content block.

              - `configs: optional BetaBrowserToolsetConfigs or null`

                Sparse per-member overrides, keyed by member name. Absent, null, and {} are equivalent; a member's defaults apply wherever its key is absent.

                - `type: optional BetaBrowserTypeConfig or null`

                  `type`'s config overrides.

                  - `defer_loading: optional boolean or null`

                    Defer loading for this member. Must resolve to the same value on every enabled member of the toolset.

                  - `enabled: optional boolean or null`

                    Whether this member is offered to the model. Default is per member, per the toolset's documentation. A member whose enabled resolves false is withheld from the served schema.

                - `close_tab: optional BetaBrowserCloseTabConfig or null`

                  `close_tab`'s config overrides.

                  - `defer_loading: optional boolean or null`

                    Defer loading for this member. Must resolve to the same value on every enabled member of the toolset.

                  - `enabled: optional boolean or null`

                    Whether this member is offered to the model. Default is per member, per the toolset's documentation. A member whose enabled resolves false is withheld from the served schema.

                - `double_click: optional BetaBrowserDoubleClickConfig or null`

                  `double_click`'s config overrides.

                  - `defer_loading: optional boolean or null`

                    Defer loading for this member. Must resolve to the same value on every enabled member of the toolset.

                  - `enabled: optional boolean or null`

                    Whether this member is offered to the model. Default is per member, per the toolset's documentation. A member whose enabled resolves false is withheld from the served schema.

                - `file_upload: optional BetaBrowserFileUploadConfig or null`

                  `file_upload`'s config overrides.

                  - `defer_loading: optional boolean or null`

                    Defer loading for this member. Must resolve to the same value on every enabled member of the toolset.

                  - `enabled: optional boolean or null`

                    Whether this member is offered to the model. Default is per member, per the toolset's documentation. A member whose enabled resolves false is withheld from the served schema.

                - `find: optional BetaBrowserFindConfig or null`

                  `find`'s config overrides.

                  - `defer_loading: optional boolean or null`

                    Defer loading for this member. Must resolve to the same value on every enabled member of the toolset.

                  - `enabled: optional boolean or null`

                    Whether this member is offered to the model. Default is per member, per the toolset's documentation. A member whose enabled resolves false is withheld from the served schema.

                - `form_input: optional BetaBrowserFormInputConfig or null`

                  `form_input`'s config overrides.

                  - `defer_loading: optional boolean or null`

                    Defer loading for this member. Must resolve to the same value on every enabled member of the toolset.

                  - `enabled: optional boolean or null`

                    Whether this member is offered to the model. Default is per member, per the toolset's documentation. A member whose enabled resolves false is withheld from the served schema.

                - `get_page_text: optional BetaBrowserGetPageTextConfig or null`

                  `get_page_text`'s config overrides.

                  - `defer_loading: optional boolean or null`

                    Defer loading for this member. Must resolve to the same value on every enabled member of the toolset.

                  - `enabled: optional boolean or null`

                    Whether this member is offered to the model. Default is per member, per the toolset's documentation. A member whose enabled resolves false is withheld from the served schema.

                - `hold_key: optional BetaBrowserHoldKeyConfig or null`

                  `hold_key`'s config overrides.

                  - `defer_loading: optional boolean or null`

                    Defer loading for this member. Must resolve to the same value on every enabled member of the toolset.

                  - `enabled: optional boolean or null`

                    Whether this member is offered to the model. Default is per member, per the toolset's documentation. A member whose enabled resolves false is withheld from the served schema.

                - `hover: optional BetaBrowserHoverConfig or null`

                  `hover`'s config overrides.

                  - `defer_loading: optional boolean or null`

                    Defer loading for this member. Must resolve to the same value on every enabled member of the toolset.

                  - `enabled: optional boolean or null`

                    Whether this member is offered to the model. Default is per member, per the toolset's documentation. A member whose enabled resolves false is withheld from the served schema.

                - `javascript_exec: optional BetaBrowserJavaScriptExecConfig or null`

                  `javascript_exec`'s config overrides.

                  - `defer_loading: optional boolean or null`

                    Defer loading for this member. Must resolve to the same value on every enabled member of the toolset.

                  - `enabled: optional boolean or null`

                    Whether this member is offered to the model. Default is per member, per the toolset's documentation. A member whose enabled resolves false is withheld from the served schema.

                - `key: optional BetaBrowserKeyConfig or null`

                  `key`'s config overrides.

                  - `defer_loading: optional boolean or null`

                    Defer loading for this member. Must resolve to the same value on every enabled member of the toolset.

                  - `enabled: optional boolean or null`

                    Whether this member is offered to the model. Default is per member, per the toolset's documentation. A member whose enabled resolves false is withheld from the served schema.

                - `left_click: optional BetaBrowserLeftClickConfig or null`

                  `left_click`'s config overrides.

                  - `defer_loading: optional boolean or null`

                    Defer loading for this member. Must resolve to the same value on every enabled member of the toolset.

                  - `enabled: optional boolean or null`

                    Whether this member is offered to the model. Default is per member, per the toolset's documentation. A member whose enabled resolves false is withheld from the served schema.

                - `left_click_drag: optional BetaBrowserLeftClickDragConfig or null`

                  `left_click_drag`'s config overrides.

                  - `defer_loading: optional boolean or null`

                    Defer loading for this member. Must resolve to the same value on every enabled member of the toolset.

                  - `enabled: optional boolean or null`

                    Whether this member is offered to the model. Default is per member, per the toolset's documentation. A member whose enabled resolves false is withheld from the served schema.

                - `left_mouse_down: optional BetaBrowserLeftMouseDownConfig or null`

                  `left_mouse_down`'s config overrides.

                  - `defer_loading: optional boolean or null`

                    Defer loading for this member. Must resolve to the same value on every enabled member of the toolset.

                  - `enabled: optional boolean or null`

                    Whether this member is offered to the model. Default is per member, per the toolset's documentation. A member whose enabled resolves false is withheld from the served schema.

                - `left_mouse_up: optional BetaBrowserLeftMouseUpConfig or null`

                  `left_mouse_up`'s config overrides.

                  - `defer_loading: optional boolean or null`

                    Defer loading for this member. Must resolve to the same value on every enabled member of the toolset.

                  - `enabled: optional boolean or null`

                    Whether this member is offered to the model. Default is per member, per the toolset's documentation. A member whose enabled resolves false is withheld from the served schema.

                - `list_tabs: optional BetaBrowserListTabsConfig or null`

                  `list_tabs`'s config overrides.

                  - `defer_loading: optional boolean or null`

                    Defer loading for this member. Must resolve to the same value on every enabled member of the toolset.

                  - `enabled: optional boolean or null`

                    Whether this member is offered to the model. Default is per member, per the toolset's documentation. A member whose enabled resolves false is withheld from the served schema.

                - `middle_click: optional BetaBrowserMiddleClickConfig or null`

                  `middle_click`'s config overrides.

                  - `defer_loading: optional boolean or null`

                    Defer loading for this member. Must resolve to the same value on every enabled member of the toolset.

                  - `enabled: optional boolean or null`

                    Whether this member is offered to the model. Default is per member, per the toolset's documentation. A member whose enabled resolves false is withheld from the served schema.

                - `mouse_move: optional BetaBrowserMouseMoveConfig or null`

                  `mouse_move`'s config overrides.

                  - `defer_loading: optional boolean or null`

                    Defer loading for this member. Must resolve to the same value on every enabled member of the toolset.

                  - `enabled: optional boolean or null`

                    Whether this member is offered to the model. Default is per member, per the toolset's documentation. A member whose enabled resolves false is withheld from the served schema.

                - `navigate: optional BetaBrowserNavigateConfig or null`

                  `navigate`'s config overrides.

                  - `defer_loading: optional boolean or null`

                    Defer loading for this member. Must resolve to the same value on every enabled member of the toolset.

                  - `enabled: optional boolean or null`

                    Whether this member is offered to the model. Default is per member, per the toolset's documentation. A member whose enabled resolves false is withheld from the served schema.

                - `new_tab: optional BetaBrowserNewTabConfig or null`

                  `new_tab`'s config overrides.

                  - `defer_loading: optional boolean or null`

                    Defer loading for this member. Must resolve to the same value on every enabled member of the toolset.

                  - `enabled: optional boolean or null`

                    Whether this member is offered to the model. Default is per member, per the toolset's documentation. A member whose enabled resolves false is withheld from the served schema.

                - `read_console: optional BetaBrowserReadConsoleConfig or null`

                  `read_console`'s config overrides.

                  - `defer_loading: optional boolean or null`

                    Defer loading for this member. Must resolve to the same value on every enabled member of the toolset.

                  - `enabled: optional boolean or null`

                    Whether this member is offered to the model. Default is per member, per the toolset's documentation. A member whose enabled resolves false is withheld from the served schema.

                - `read_network: optional BetaBrowserReadNetworkConfig or null`

                  `read_network`'s config overrides.

                  - `defer_loading: optional boolean or null`

                    Defer loading for this member. Must resolve to the same value on every enabled member of the toolset.

                  - `enabled: optional boolean or null`

                    Whether this member is offered to the model. Default is per member, per the toolset's documentation. A member whose enabled resolves false is withheld from the served schema.

                - `read_page: optional BetaBrowserReadPageConfig or null`

                  `read_page`'s config overrides.

                  - `defer_loading: optional boolean or null`

                    Defer loading for this member. Must resolve to the same value on every enabled member of the toolset.

                  - `enabled: optional boolean or null`

                    Whether this member is offered to the model. Default is per member, per the toolset's documentation. A member whose enabled resolves false is withheld from the served schema.

                - `right_click: optional BetaBrowserRightClickConfig or null`

                  `right_click`'s config overrides.

                  - `defer_loading: optional boolean or null`

                    Defer loading for this member. Must resolve to the same value on every enabled member of the toolset.

                  - `enabled: optional boolean or null`

                    Whether this member is offered to the model. Default is per member, per the toolset's documentation. A member whose enabled resolves false is withheld from the served schema.

                - `screenshot: optional BetaBrowserScreenshotConfig or null`

                  `screenshot`'s config overrides.

                  - `defer_loading: optional boolean or null`

                    Defer loading for this member. Must resolve to the same value on every enabled member of the toolset.

                  - `enabled: optional boolean or null`

                    Whether this member is offered to the model. Default is per member, per the toolset's documentation. A member whose enabled resolves false is withheld from the served schema.

                - `scroll: optional BetaBrowserScrollConfig or null`

                  `scroll`'s config overrides.

                  - `defer_loading: optional boolean or null`

                    Defer loading for this member. Must resolve to the same value on every enabled member of the toolset.

                  - `enabled: optional boolean or null`

                    Whether this member is offered to the model. Default is per member, per the toolset's documentation. A member whose enabled resolves false is withheld from the served schema.

                - `scroll_to: optional BetaBrowserScrollToConfig or null`

                  `scroll_to`'s config overrides.

                  - `defer_loading: optional boolean or null`

                    Defer loading for this member. Must resolve to the same value on every enabled member of the toolset.

                  - `enabled: optional boolean or null`

                    Whether this member is offered to the model. Default is per member, per the toolset's documentation. A member whose enabled resolves false is withheld from the served schema.

                - `switch_tab: optional BetaBrowserSwitchTabConfig or null`

                  `switch_tab`'s config overrides.

                  - `defer_loading: optional boolean or null`

                    Defer loading for this member. Must resolve to the same value on every enabled member of the toolset.

                  - `enabled: optional boolean or null`

                    Whether this member is offered to the model. Default is per member, per the toolset's documentation. A member whose enabled resolves false is withheld from the served schema.

                - `triple_click: optional BetaBrowserTripleClickConfig or null`

                  `triple_click`'s config overrides.

                  - `defer_loading: optional boolean or null`

                    Defer loading for this member. Must resolve to the same value on every enabled member of the toolset.

                  - `enabled: optional boolean or null`

                    Whether this member is offered to the model. Default is per member, per the toolset's documentation. A member whose enabled resolves false is withheld from the served schema.

                - `wait: optional BetaBrowserWaitConfig or null`

                  `wait`'s config overrides.

                  - `defer_loading: optional boolean or null`

                    Defer loading for this member. Must resolve to the same value on every enabled member of the toolset.

                  - `enabled: optional boolean or null`

                    Whether this member is offered to the model. Default is per member, per the toolset's documentation. A member whose enabled resolves false is withheld from the served schema.

                - `zoom: optional BetaBrowserZoomConfig or null`

                  `zoom`'s config overrides.

                  - `defer_loading: optional boolean or null`

                    Defer loading for this member. Must resolve to the same value on every enabled member of the toolset.

                  - `enabled: optional boolean or null`

                    Whether this member is offered to the model. Default is per member, per the toolset's documentation. A member whose enabled resolves false is withheld from the served schema.

            - `BetaToolComputerUse20241022 object`

              - `type: "computer_20241022"`

              - `display_height_px: number`

                The height of the display in pixels.

                minimum: 1

              - `display_width_px: number`

                The width of the display in pixels.

                minimum: 1

              - `name: "computer"`

                Name of the tool.

                This is how the tool will be called by the model and in `tool_use` blocks.

              - `allowed_callers: optional array of "direct" or "code_execution_20250825" or "code_execution_20260120" or "code_execution_20260521"`

                - `"direct"`

                - `"code_execution_20250825"`

                - `"code_execution_20260120"`

                - `"code_execution_20260521"`

              - `cache_control: optional BetaCacheControlEphemeral or null`

                Create a cache control breakpoint at this content block.

              - `defer_loading: optional boolean`

                If true, tool will not be included in initial system prompt. Only loaded when returned via tool_reference from tool search.

              - `display_number: optional number or null`

                The X11 display number (e.g. 0, 1) for the display.

                minimum: 0

              - `input_examples: optional array of map[unknown]`

              - `strict: optional boolean`

                When true, guarantees schema validation on tool names and inputs

            - `BetaMemoryTool20250818 object`

              - `type: "memory_20250818"`

              - `name: "memory"`

                Name of the tool.

                This is how the tool will be called by the model and in `tool_use` blocks.

              - `allowed_callers: optional array of "direct" or "code_execution_20250825" or "code_execution_20260120" or "code_execution_20260521"`

                - `"direct"`

                - `"code_execution_20250825"`

                - `"code_execution_20260120"`

                - `"code_execution_20260521"`

              - `cache_control: optional BetaCacheControlEphemeral or null`

                Create a cache control breakpoint at this content block.

              - `defer_loading: optional boolean`

                If true, tool will not be included in initial system prompt. Only loaded when returned via tool_reference from tool search.

              - `input_examples: optional array of map[unknown]`

              - `strict: optional boolean`

                When true, guarantees schema validation on tool names and inputs

            - `BetaToolComputerUse20250124 object`

              - `type: "computer_20250124"`

              - `display_height_px: number`

                The height of the display in pixels.

                minimum: 1

              - `display_width_px: number`

                The width of the display in pixels.

                minimum: 1

              - `name: "computer"`

                Name of the tool.

                This is how the tool will be called by the model and in `tool_use` blocks.

              - `allowed_callers: optional array of "direct" or "code_execution_20250825" or "code_execution_20260120" or "code_execution_20260521"`

                - `"direct"`

                - `"code_execution_20250825"`

                - `"code_execution_20260120"`

                - `"code_execution_20260521"`

              - `cache_control: optional BetaCacheControlEphemeral or null`

                Create a cache control breakpoint at this content block.

              - `defer_loading: optional boolean`

                If true, tool will not be included in initial system prompt. Only loaded when returned via tool_reference from tool search.

              - `display_number: optional number or null`

                The X11 display number (e.g. 0, 1) for the display.

                minimum: 0

              - `input_examples: optional array of map[unknown]`

              - `strict: optional boolean`

                When true, guarantees schema validation on tool names and inputs

            - `BetaToolTextEditor20241022 object`

              - `type: "text_editor_20241022"`

              - `name: "str_replace_editor"`

                Name of the tool.

                This is how the tool will be called by the model and in `tool_use` blocks.

              - `allowed_callers: optional array of "direct" or "code_execution_20250825" or "code_execution_20260120" or "code_execution_20260521"`

                - `"direct"`

                - `"code_execution_20250825"`

                - `"code_execution_20260120"`

                - `"code_execution_20260521"`

              - `cache_control: optional BetaCacheControlEphemeral or null`

                Create a cache control breakpoint at this content block.

              - `defer_loading: optional boolean`

                If true, tool will not be included in initial system prompt. Only loaded when returned via tool_reference from tool search.

              - `input_examples: optional array of map[unknown]`

              - `strict: optional boolean`

                When true, guarantees schema validation on tool names and inputs

            - `BetaToolComputerUse20251124 object`

              - `type: "computer_20251124"`

              - `display_height_px: number`

                The height of the display in pixels.

                minimum: 1

              - `display_width_px: number`

                The width of the display in pixels.

                minimum: 1

              - `name: "computer"`

                Name of the tool.

                This is how the tool will be called by the model and in `tool_use` blocks.

              - `allowed_callers: optional array of "direct" or "code_execution_20250825" or "code_execution_20260120" or "code_execution_20260521"`

                - `"direct"`

                - `"code_execution_20250825"`

                - `"code_execution_20260120"`

                - `"code_execution_20260521"`

              - `cache_control: optional BetaCacheControlEphemeral or null`

                Create a cache control breakpoint at this content block.

              - `defer_loading: optional boolean`

                If true, tool will not be included in initial system prompt. Only loaded when returned via tool_reference from tool search.

              - `display_number: optional number or null`

                The X11 display number (e.g. 0, 1) for the display.

                minimum: 0

              - `enable_zoom: optional boolean`

                Whether to enable an action to take a zoomed-in screenshot of the screen.

              - `input_examples: optional array of map[unknown]`

              - `strict: optional boolean`

                When true, guarantees schema validation on tool names and inputs

            - `BetaComputerToolset20260801 object`

              The computer toolset: a single `tools[]` entry (carrying no
              `name`) that declares the computer tool family. The model is
              served the family's tool with any members disabled via `configs`
              removed from its schema. Every member is enabled by default, zoom
              included. The single-tool options `display_number` and
              `enable_zoom` are not fields of a toolset entry — it carries only
              `type`, `configs`, and `cache_control`; zoom is controlled
              via `configs.zoom.enabled`.

              - `type: "computer_toolset_20260801"`

              - `cache_control: optional BetaCacheControlEphemeral or null`

                Create a cache control breakpoint at this content block.

              - `configs: optional BetaComputerToolsetConfigs or null`

                Sparse per-member overrides, keyed by member name. Absent, null, and {} are equivalent; a member's defaults apply wherever its key is absent.

                - `type: optional BetaComputerTypeConfig or null`

                  `type`'s config overrides.

                  - `defer_loading: optional boolean or null`

                    Defer loading for this member. Must resolve to the same value on every enabled member of the toolset.

                  - `enabled: optional boolean or null`

                    Whether this member is offered to the model. Default is per member, per the toolset's documentation. A member whose enabled resolves false is withheld from the served schema.

                - `cursor_position: optional BetaComputerCursorPositionConfig or null`

                  `cursor_position`'s config overrides.

                  - `defer_loading: optional boolean or null`

                    Defer loading for this member. Must resolve to the same value on every enabled member of the toolset.

                  - `enabled: optional boolean or null`

                    Whether this member is offered to the model. Default is per member, per the toolset's documentation. A member whose enabled resolves false is withheld from the served schema.

                - `double_click: optional BetaComputerDoubleClickConfig or null`

                  `double_click`'s config overrides.

                  - `defer_loading: optional boolean or null`

                    Defer loading for this member. Must resolve to the same value on every enabled member of the toolset.

                  - `enabled: optional boolean or null`

                    Whether this member is offered to the model. Default is per member, per the toolset's documentation. A member whose enabled resolves false is withheld from the served schema.

                - `hold_key: optional BetaComputerHoldKeyConfig or null`

                  `hold_key`'s config overrides.

                  - `defer_loading: optional boolean or null`

                    Defer loading for this member. Must resolve to the same value on every enabled member of the toolset.

                  - `enabled: optional boolean or null`

                    Whether this member is offered to the model. Default is per member, per the toolset's documentation. A member whose enabled resolves false is withheld from the served schema.

                - `key: optional BetaComputerKeyConfig or null`

                  `key`'s config overrides.

                  - `defer_loading: optional boolean or null`

                    Defer loading for this member. Must resolve to the same value on every enabled member of the toolset.

                  - `enabled: optional boolean or null`

                    Whether this member is offered to the model. Default is per member, per the toolset's documentation. A member whose enabled resolves false is withheld from the served schema.

                - `left_click: optional BetaComputerLeftClickConfig or null`

                  `left_click`'s config overrides.

                  - `defer_loading: optional boolean or null`

                    Defer loading for this member. Must resolve to the same value on every enabled member of the toolset.

                  - `enabled: optional boolean or null`

                    Whether this member is offered to the model. Default is per member, per the toolset's documentation. A member whose enabled resolves false is withheld from the served schema.

                - `left_click_drag: optional BetaComputerLeftClickDragConfig or null`

                  `left_click_drag`'s config overrides.

                  - `defer_loading: optional boolean or null`

                    Defer loading for this member. Must resolve to the same value on every enabled member of the toolset.

                  - `enabled: optional boolean or null`

                    Whether this member is offered to the model. Default is per member, per the toolset's documentation. A member whose enabled resolves false is withheld from the served schema.

                - `left_mouse_down: optional BetaComputerLeftMouseDownConfig or null`

                  `left_mouse_down`'s config overrides.

                  - `defer_loading: optional boolean or null`

                    Defer loading for this member. Must resolve to the same value on every enabled member of the toolset.

                  - `enabled: optional boolean or null`

                    Whether this member is offered to the model. Default is per member, per the toolset's documentation. A member whose enabled resolves false is withheld from the served schema.

                - `left_mouse_up: optional BetaComputerLeftMouseUpConfig or null`

                  `left_mouse_up`'s config overrides.

                  - `defer_loading: optional boolean or null`

                    Defer loading for this member. Must resolve to the same value on every enabled member of the toolset.

                  - `enabled: optional boolean or null`

                    Whether this member is offered to the model. Default is per member, per the toolset's documentation. A member whose enabled resolves false is withheld from the served schema.

                - `middle_click: optional BetaComputerMiddleClickConfig or null`

                  `middle_click`'s config overrides.

                  - `defer_loading: optional boolean or null`

                    Defer loading for this member. Must resolve to the same value on every enabled member of the toolset.

                  - `enabled: optional boolean or null`

                    Whether this member is offered to the model. Default is per member, per the toolset's documentation. A member whose enabled resolves false is withheld from the served schema.

                - `mouse_move: optional BetaComputerMouseMoveConfig or null`

                  `mouse_move`'s config overrides.

                  - `defer_loading: optional boolean or null`

                    Defer loading for this member. Must resolve to the same value on every enabled member of the toolset.

                  - `enabled: optional boolean or null`

                    Whether this member is offered to the model. Default is per member, per the toolset's documentation. A member whose enabled resolves false is withheld from the served schema.

                - `right_click: optional BetaComputerRightClickConfig or null`

                  `right_click`'s config overrides.

                  - `defer_loading: optional boolean or null`

                    Defer loading for this member. Must resolve to the same value on every enabled member of the toolset.

                  - `enabled: optional boolean or null`

                    Whether this member is offered to the model. Default is per member, per the toolset's documentation. A member whose enabled resolves false is withheld from the served schema.

                - `screenshot: optional BetaComputerScreenshotConfig or null`

                  `screenshot`'s config overrides.

                  - `defer_loading: optional boolean or null`

                    Defer loading for this member. Must resolve to the same value on every enabled member of the toolset.

                  - `enabled: optional boolean or null`

                    Whether this member is offered to the model. Default is per member, per the toolset's documentation. A member whose enabled resolves false is withheld from the served schema.

                - `scroll: optional BetaComputerScrollConfig or null`

                  `scroll`'s config overrides.

                  - `defer_loading: optional boolean or null`

                    Defer loading for this member. Must resolve to the same value on every enabled member of the toolset.

                  - `enabled: optional boolean or null`

                    Whether this member is offered to the model. Default is per member, per the toolset's documentation. A member whose enabled resolves false is withheld from the served schema.

                - `triple_click: optional BetaComputerTripleClickConfig or null`

                  `triple_click`'s config overrides.

                  - `defer_loading: optional boolean or null`

                    Defer loading for this member. Must resolve to the same value on every enabled member of the toolset.

                  - `enabled: optional boolean or null`

                    Whether this member is offered to the model. Default is per member, per the toolset's documentation. A member whose enabled resolves false is withheld from the served schema.

                - `wait: optional BetaComputerWaitConfig or null`

                  `wait`'s config overrides.

                  - `defer_loading: optional boolean or null`

                    Defer loading for this member. Must resolve to the same value on every enabled member of the toolset.

                  - `enabled: optional boolean or null`

                    Whether this member is offered to the model. Default is per member, per the toolset's documentation. A member whose enabled resolves false is withheld from the served schema.

                - `zoom: optional BetaComputerZoomConfig or null`

                  `zoom`'s config overrides.

                  - `defer_loading: optional boolean or null`

                    Defer loading for this member. Must resolve to the same value on every enabled member of the toolset.

                  - `enabled: optional boolean or null`

                    Whether this member is offered to the model. Default is per member, per the toolset's documentation. A member whose enabled resolves false is withheld from the served schema.

            - `BetaToolTextEditor20250124 object`

              - `type: "text_editor_20250124"`

              - `name: "str_replace_editor"`

                Name of the tool.

                This is how the tool will be called by the model and in `tool_use` blocks.

              - `allowed_callers: optional array of "direct" or "code_execution_20250825" or "code_execution_20260120" or "code_execution_20260521"`

                - `"direct"`

                - `"code_execution_20250825"`

                - `"code_execution_20260120"`

                - `"code_execution_20260521"`

              - `cache_control: optional BetaCacheControlEphemeral or null`

                Create a cache control breakpoint at this content block.

              - `defer_loading: optional boolean`

                If true, tool will not be included in initial system prompt. Only loaded when returned via tool_reference from tool search.

              - `input_examples: optional array of map[unknown]`

              - `strict: optional boolean`

                When true, guarantees schema validation on tool names and inputs

            - `BetaToolTextEditor20250429 object`

              - `type: "text_editor_20250429"`

              - `name: "str_replace_based_edit_tool"`

                Name of the tool.

                This is how the tool will be called by the model and in `tool_use` blocks.

              - `allowed_callers: optional array of "direct" or "code_execution_20250825" or "code_execution_20260120" or "code_execution_20260521"`

                - `"direct"`

                - `"code_execution_20250825"`

                - `"code_execution_20260120"`

                - `"code_execution_20260521"`

              - `cache_control: optional BetaCacheControlEphemeral or null`

                Create a cache control breakpoint at this content block.

              - `defer_loading: optional boolean`

                If true, tool will not be included in initial system prompt. Only loaded when returned via tool_reference from tool search.

              - `input_examples: optional array of map[unknown]`

              - `strict: optional boolean`

                When true, guarantees schema validation on tool names and inputs

            - `BetaToolTextEditor20250728 object`

              - `type: "text_editor_20250728"`

              - `name: "str_replace_based_edit_tool"`

                Name of the tool.

                This is how the tool will be called by the model and in `tool_use` blocks.

              - `allowed_callers: optional array of "direct" or "code_execution_20250825" or "code_execution_20260120" or "code_execution_20260521"`

                - `"direct"`

                - `"code_execution_20250825"`

                - `"code_execution_20260120"`

                - `"code_execution_20260521"`

              - `cache_control: optional BetaCacheControlEphemeral or null`

                Create a cache control breakpoint at this content block.

              - `defer_loading: optional boolean`

                If true, tool will not be included in initial system prompt. Only loaded when returned via tool_reference from tool search.

              - `input_examples: optional array of map[unknown]`

              - `max_characters: optional number or null`

                Maximum number of characters to display when viewing a file. If not specified, defaults to displaying the full file.

                minimum: 1

              - `strict: optional boolean`

                When true, guarantees schema validation on tool names and inputs

            - `BetaWebSearchTool20250305 object`

              - `type: "web_search_20250305"`

              - `name: "web_search"`

                Name of the tool.

                This is how the tool will be called by the model and in `tool_use` blocks.

              - `allowed_callers: optional array of "direct" or "code_execution_20250825" or "code_execution_20260120" or "code_execution_20260521"`

                - `"direct"`

                - `"code_execution_20250825"`

                - `"code_execution_20260120"`

                - `"code_execution_20260521"`

              - `allowed_domains: optional array of string or null`

                If provided, only these domains will be included in results. Cannot be used alongside `blocked_domains`.

              - `blocked_domains: optional array of string or null`

                If provided, these domains will never appear in results. Cannot be used alongside `allowed_domains`.

              - `cache_control: optional BetaCacheControlEphemeral or null`

                Create a cache control breakpoint at this content block.

              - `defer_loading: optional boolean`

                If true, tool will not be included in initial system prompt. Only loaded when returned via tool_reference from tool search.

              - `max_uses: optional number or null`

                Maximum number of times the tool can be used in the API request.

                minimum: 1

              - `strict: optional boolean`

                When true, guarantees schema validation on tool names and inputs

              - `user_location: optional BetaUserLocation or null`

                Parameters for the user's location. Used to provide more relevant search results.

                - `type: "approximate"`

                - `city: optional string or null`

                  The city of the user.

                  minLength: 1, maxLength: 255

                - `country: optional string or null`

                  The two letter [ISO country code](https://en.wikipedia.org/wiki/ISO_3166-1_alpha-2) of the user.

                  minLength: 2, maxLength: 2

                - `region: optional string or null`

                  The region of the user.

                  minLength: 1, maxLength: 255

                - `timezone: optional string or null`

                  The [IANA timezone](https://nodatime.org/TimeZones) of the user.

                  minLength: 1, maxLength: 255

            - `BetaWebFetchTool20250910 object`

              - `type: "web_fetch_20250910"`

              - `name: "web_fetch"`

                Name of the tool.

                This is how the tool will be called by the model and in `tool_use` blocks.

              - `allowed_callers: optional array of "direct" or "code_execution_20250825" or "code_execution_20260120" or "code_execution_20260521"`

                - `"direct"`

                - `"code_execution_20250825"`

                - `"code_execution_20260120"`

                - `"code_execution_20260521"`

              - `allowed_domains: optional array of string or null`

                List of domains to allow fetching from

              - `blocked_domains: optional array of string or null`

                List of domains to block fetching from

              - `cache_control: optional BetaCacheControlEphemeral or null`

                Create a cache control breakpoint at this content block.

              - `citations: optional BetaCitationsConfigParam or null`

                Citations configuration for fetched documents. Citations are disabled by default.

                - `enabled: optional boolean`

              - `defer_loading: optional boolean`

                If true, tool will not be included in initial system prompt. Only loaded when returned via tool_reference from tool search.

              - `max_content_tokens: optional number or null`

                Maximum number of tokens used by including web page text content in the context. The limit is approximate and does not apply to binary content such as PDFs.

                minimum: 1

              - `max_uses: optional number or null`

                Maximum number of times the tool can be used in the API request.

                minimum: 1

              - `strict: optional boolean`

                When true, guarantees schema validation on tool names and inputs

              - `url_sources: optional BetaWebFetchURLSources or null`

                Which sources contribute to the set of URLs the tool may fetch. Omitted means every source.

                - `client_tool_results: optional BetaWebFetchURLSourceAll or BetaWebFetchURLSourceNone or BetaWebFetchURLSourceOnly or BetaWebFetchURLSourceExcept`

                  Which client tools' results contribute fetchable URLs: "all", "none", or an only or except list of client tool names from tools[].

                  - `BetaWebFetchURLSourceAll object`

                    The `url_sources` variant under which a source contributes in
                    full: every result of the tool filter's source, or all user input.

                    - `type: "all"`

                  - `BetaWebFetchURLSourceNone object`

                    The `url_sources` variant under which a source contributes nothing:
                    no result of the tool filter's source, or no user input.

                    - `type: "none"`

                  - `BetaWebFetchURLSourceOnly object`

                    The tool filter variant under which only the named tools' results
                    contribute.

                    - `type: "only"`

                    - `tools: array of BetaWebFetchURLSourceToolReference`

                      - `type: "tool_reference"`

                      - `name: string`

                  - `BetaWebFetchURLSourceExcept object`

                    The tool filter variant under which every result but the named
                    tools' contributes.

                    - `type: "except"`

                    - `tools: array of BetaWebFetchURLSourceToolReference`

                      - `type: "tool_reference"`

                      - `name: string`

                - `server_tool_results: optional BetaWebFetchURLSourceAll or BetaWebFetchURLSourceNone or BetaWebFetchURLSourceOnly or BetaWebFetchURLSourceExcept`

                  Which server tools' results contribute fetchable URLs: "all", "none", or an only or except list of server tool names from tools[]; only web_search and web_fetch results ever contribute.

                  - `BetaWebFetchURLSourceAll object`

                    The `url_sources` variant under which a source contributes in
                    full: every result of the tool filter's source, or all user input.

                  - `BetaWebFetchURLSourceNone object`

                    The `url_sources` variant under which a source contributes nothing:
                    no result of the tool filter's source, or no user input.

                  - `BetaWebFetchURLSourceOnly object`

                    The tool filter variant under which only the named tools' results
                    contribute.

                  - `BetaWebFetchURLSourceExcept object`

                    The tool filter variant under which every result but the named
                    tools' contributes.

                - `user_input: optional BetaWebFetchURLSourceAll or BetaWebFetchURLSourceNone`

                  Whether URLs in user messages are fetchable: "all" or "none".

                  - `BetaWebFetchURLSourceAll object`

                    The `url_sources` variant under which a source contributes in
                    full: every result of the tool filter's source, or all user input.

                  - `BetaWebFetchURLSourceNone object`

                    The `url_sources` variant under which a source contributes nothing:
                    no result of the tool filter's source, or no user input.

            - `BetaWebSearchTool20260209 object`

              - `type: "web_search_20260209"`

              - `name: "web_search"`

                Name of the tool.

                This is how the tool will be called by the model and in `tool_use` blocks.

              - `allowed_callers: optional array of "direct" or "code_execution_20250825" or "code_execution_20260120" or "code_execution_20260521"`

                - `"direct"`

                - `"code_execution_20250825"`

                - `"code_execution_20260120"`

                - `"code_execution_20260521"`

              - `allowed_domains: optional array of string or null`

                If provided, only these domains will be included in results. Cannot be used alongside `blocked_domains`.

              - `blocked_domains: optional array of string or null`

                If provided, these domains will never appear in results. Cannot be used alongside `allowed_domains`.

              - `cache_control: optional BetaCacheControlEphemeral or null`

                Create a cache control breakpoint at this content block.

              - `defer_loading: optional boolean`

                If true, tool will not be included in initial system prompt. Only loaded when returned via tool_reference from tool search.

              - `max_uses: optional number or null`

                Maximum number of times the tool can be used in the API request.

                minimum: 1

              - `strict: optional boolean`

                When true, guarantees schema validation on tool names and inputs

              - `user_location: optional BetaUserLocation or null`

                Parameters for the user's location. Used to provide more relevant search results.

            - `BetaWebFetchTool20260209 object`

              - `type: "web_fetch_20260209"`

              - `name: "web_fetch"`

                Name of the tool.

                This is how the tool will be called by the model and in `tool_use` blocks.

              - `allowed_callers: optional array of "direct" or "code_execution_20250825" or "code_execution_20260120" or "code_execution_20260521"`

                - `"direct"`

                - `"code_execution_20250825"`

                - `"code_execution_20260120"`

                - `"code_execution_20260521"`

              - `allowed_domains: optional array of string or null`

                List of domains to allow fetching from

              - `blocked_domains: optional array of string or null`

                List of domains to block fetching from

              - `cache_control: optional BetaCacheControlEphemeral or null`

                Create a cache control breakpoint at this content block.

              - `citations: optional BetaCitationsConfigParam or null`

                Citations configuration for fetched documents. Citations are disabled by default.

              - `defer_loading: optional boolean`

                If true, tool will not be included in initial system prompt. Only loaded when returned via tool_reference from tool search.

              - `max_content_tokens: optional number or null`

                Maximum number of tokens used by including web page text content in the context. The limit is approximate and does not apply to binary content such as PDFs.

                minimum: 1

              - `max_uses: optional number or null`

                Maximum number of times the tool can be used in the API request.

                minimum: 1

              - `strict: optional boolean`

                When true, guarantees schema validation on tool names and inputs

              - `url_sources: optional BetaWebFetchURLSources or null`

                Which sources contribute to the set of URLs the tool may fetch. Omitted means every source.

            - `BetaWebFetchTool20260309 object`

              Web fetch tool with use_cache parameter for bypassing cached content.

              - `type: "web_fetch_20260309"`

              - `name: "web_fetch"`

                Name of the tool.

                This is how the tool will be called by the model and in `tool_use` blocks.

              - `allowed_callers: optional array of "direct" or "code_execution_20250825" or "code_execution_20260120" or "code_execution_20260521"`

                - `"direct"`

                - `"code_execution_20250825"`

                - `"code_execution_20260120"`

                - `"code_execution_20260521"`

              - `allowed_domains: optional array of string or null`

                List of domains to allow fetching from

              - `blocked_domains: optional array of string or null`

                List of domains to block fetching from

              - `cache_control: optional BetaCacheControlEphemeral or null`

                Create a cache control breakpoint at this content block.

              - `citations: optional BetaCitationsConfigParam or null`

                Citations configuration for fetched documents. Citations are disabled by default.

              - `defer_loading: optional boolean`

                If true, tool will not be included in initial system prompt. Only loaded when returned via tool_reference from tool search.

              - `max_content_tokens: optional number or null`

                Maximum number of tokens used by including web page text content in the context. The limit is approximate and does not apply to binary content such as PDFs.

                minimum: 1

              - `max_uses: optional number or null`

                Maximum number of times the tool can be used in the API request.

                minimum: 1

              - `strict: optional boolean`

                When true, guarantees schema validation on tool names and inputs

              - `url_sources: optional BetaWebFetchURLSources or null`

                Which sources contribute to the set of URLs the tool may fetch. Omitted means every source.

              - `use_cache: optional boolean`

                Whether to use cached content. Set to false to bypass the cache and fetch fresh content. Only set to false when the user explicitly requests fresh content or when fetching rapidly-changing sources.

            - `BetaWebSearchTool20260318 object`

              - `type: "web_search_20260318"`

              - `name: "web_search"`

                Name of the tool.

                This is how the tool will be called by the model and in `tool_use` blocks.

              - `allowed_callers: optional array of "direct" or "code_execution_20250825" or "code_execution_20260120" or "code_execution_20260521"`

                - `"direct"`

                - `"code_execution_20250825"`

                - `"code_execution_20260120"`

                - `"code_execution_20260521"`

              - `allowed_domains: optional array of string or null`

                If provided, only these domains will be included in results. Cannot be used alongside `blocked_domains`.

              - `blocked_domains: optional array of string or null`

                If provided, these domains will never appear in results. Cannot be used alongside `allowed_domains`.

              - `cache_control: optional BetaCacheControlEphemeral or null`

                Create a cache control breakpoint at this content block.

              - `defer_loading: optional boolean`

                If true, tool will not be included in initial system prompt. Only loaded when returned via tool_reference from tool search.

              - `max_uses: optional number or null`

                Maximum number of times the tool can be used in the API request.

                minimum: 1

              - `response_inclusion: optional "full" or "excluded"`

                How this tool's result blocks appear in the API response when the result was consumed by a completed code_execution call in the same turn. 'full' returns the complete content (default). 'excluded' drops the nested server_tool_use and result block pair entirely. Results from direct calls, or from code_execution calls that paused before completing, are always returned in full so they can be sent back on the next turn.

                - `"full"`

                - `"excluded"`

              - `strict: optional boolean`

                When true, guarantees schema validation on tool names and inputs

              - `user_location: optional BetaUserLocation or null`

                Parameters for the user's location. Used to provide more relevant search results.

            - `BetaWebFetchTool20260318 object`

              - `type: "web_fetch_20260318"`

              - `name: "web_fetch"`

                Name of the tool.

                This is how the tool will be called by the model and in `tool_use` blocks.

              - `allowed_callers: optional array of "direct" or "code_execution_20250825" or "code_execution_20260120" or "code_execution_20260521"`

                - `"direct"`

                - `"code_execution_20250825"`

                - `"code_execution_20260120"`

                - `"code_execution_20260521"`

              - `allowed_domains: optional array of string or null`

                List of domains to allow fetching from

              - `blocked_domains: optional array of string or null`

                List of domains to block fetching from

              - `cache_control: optional BetaCacheControlEphemeral or null`

                Create a cache control breakpoint at this content block.

              - `citations: optional BetaCitationsConfigParam or null`

                Citations configuration for fetched documents. Citations are disabled by default.

              - `defer_loading: optional boolean`

                If true, tool will not be included in initial system prompt. Only loaded when returned via tool_reference from tool search.

              - `max_content_tokens: optional number or null`

                Maximum number of tokens used by including web page text content in the context. The limit is approximate and does not apply to binary content such as PDFs.

                minimum: 1

              - `max_uses: optional number or null`

                Maximum number of times the tool can be used in the API request.

                minimum: 1

              - `response_inclusion: optional "full" or "excluded"`

                How this tool's result blocks appear in the API response when the result was consumed by a completed code_execution call in the same turn. 'full' returns the complete content (default). 'excluded' drops the nested server_tool_use and result block pair entirely. Results from direct calls, or from code_execution calls that paused before completing, are always returned in full so they can be sent back on the next turn.

                - `"full"`

                - `"excluded"`

              - `strict: optional boolean`

                When true, guarantees schema validation on tool names and inputs

              - `url_sources: optional BetaWebFetchURLSources or null`

                Which sources contribute to the set of URLs the tool may fetch. Omitted means every source.

              - `use_cache: optional boolean`

                Whether to use cached content. Set to false to bypass the cache and fetch fresh content. Only set to false when the user explicitly requests fresh content or when fetching rapidly-changing sources.

            - `BetaAdvisorTool20260301 object`

              - `type: "advisor_20260301"`

              - `model: Model`

                The model that will complete your prompt.

                See [models](https://docs.anthropic.com/en/docs/models-overview) for additional details and options.

                - `"claude-opus-5-6"`

                  Powerful intelligence for coding, knowledge work, and long-running agents

                - `"claude-sonnet-5-6"`

                  Efficient model for coding and agents

                - `"claude-fable-5-2"`

                  Built for the most ambitious work in coding, enterprise workflows, and the sciences

                - `"claude-mythos-5-2"`

                  Built for the most demanding cybersecurity and life sciences research, available through verification programs

                - `"claude-haiku-5-5"`

                  Fastest model for high-volume, real-time tasks

                - `"claude-sonnet-5-5"`

                  Efficient model for coding and agents

                - `"claude-fable-5-1"`

                  Frontier intelligence for ambitious tasks across coding, scientific discovery, and enterprise workflows

                - `"claude-opus-5-5"`

                  Powerful intelligence for coding, knowledge work, and long-running agents

                - `"claude-mythos-5-1"`

                  Our most capable model for cybersecurity and biology research, available through trusted access programs

                - `"claude-sonnet-5"`

                  Efficient model for coding and agents

                - `"claude-fable-5"`

                  Next generation of intelligence for the hardest knowledge work and coding problems

                - `"claude-mythos-5"`

                  Most capable model for cybersecurity and biology research

                - `"claude-opus-5"`

                  Powerful intelligence for long-running agents and coding

                - `"claude-opus-4-8"`

                  Powerful intelligence for long-running agents and coding

                - `"claude-opus-4-7"`

                  Powerful intelligence for long-running agents and coding

                - `"claude-opus-4-6"`

                  Powerful intelligence for long-running agents and coding

                - `"claude-sonnet-4-6"`

                  Best combination of speed and intelligence

                - `"claude-haiku-4-5"`

                - `"claude-haiku-4-5-20251001"`

                - `"claude-opus-4-5"`

                  **Deprecated**: Will reach end-of-life on January 22, 2027. Please migrate to claude-opus-5-5. Visit https://docs.anthropic.com/en/docs/resources/model-deprecations for more information.

                  Powerful intelligence for long-running agents and coding

                - `"claude-opus-4-5-20251101"`

                  **Deprecated**: Will reach end-of-life on January 22, 2027. Please migrate to claude-opus-5-5. Visit https://docs.anthropic.com/en/docs/resources/model-deprecations for more information.

                  Powerful intelligence for long-running agents and coding

                - `string`

              - `name: "advisor"`

                Name of the tool.

                This is how the tool will be called by the model and in `tool_use` blocks.

              - `allowed_callers: optional array of "direct" or "code_execution_20250825" or "code_execution_20260120" or "code_execution_20260521"`

                - `"direct"`

                - `"code_execution_20250825"`

                - `"code_execution_20260120"`

                - `"code_execution_20260521"`

              - `cache_control: optional BetaCacheControlEphemeral or null`

                Create a cache control breakpoint at this content block.

              - `caching: optional BetaCacheControlEphemeral or null`

                Caching for the advisor's own prompt. When set, each advisor call writes a cache entry at the given TTL so subsequent calls in the same conversation read the stable prefix. When omitted, the advisor prompt is not cached.

              - `defer_loading: optional boolean`

                If true, tool will not be included in initial system prompt. Only loaded when returned via tool_reference from tool search.

              - `max_tokens: optional number or null`

                Bounds the advisor's total output (thinking + text) per call. When the advisor hits this cap, the returned advisor_result or advisor_redacted_result block carries stop_reason='max_tokens', and a truncation note is appended to the advice text the worker model sees (inside the encrypted blob in redacted mode). When set, the API also passes the advisor its remaining-token budget, so the advisor shapes its output toward the cap. When omitted, the advisor model's default output cap applies and the API doesn't pass a budget.

                minimum: 1024

              - `max_uses: optional number or null`

                Maximum number of times the tool can be used in the API request.

                minimum: 1

              - `strict: optional boolean`

                When true, guarantees schema validation on tool names and inputs

            - `BetaToolSearchToolBM25_20251119 object`

              - `type: "tool_search_tool_bm25_20251119" or "tool_search_tool_bm25"`

                - `"tool_search_tool_bm25_20251119"`

                - `"tool_search_tool_bm25"`

              - `name: "tool_search_tool_bm25"`

                Name of the tool.

                This is how the tool will be called by the model and in `tool_use` blocks.

              - `allowed_callers: optional array of "direct" or "code_execution_20250825" or "code_execution_20260120" or "code_execution_20260521"`

                - `"direct"`

                - `"code_execution_20250825"`

                - `"code_execution_20260120"`

                - `"code_execution_20260521"`

              - `cache_control: optional BetaCacheControlEphemeral or null`

                Create a cache control breakpoint at this content block.

              - `defer_loading: optional boolean`

                If true, tool will not be included in initial system prompt. Only loaded when returned via tool_reference from tool search.

              - `strict: optional boolean`

                When true, guarantees schema validation on tool names and inputs

            - `BetaToolSearchToolRegex20251119 object`

              - `type: "tool_search_tool_regex_20251119" or "tool_search_tool_regex"`

                - `"tool_search_tool_regex_20251119"`

                - `"tool_search_tool_regex"`

              - `name: "tool_search_tool_regex"`

                Name of the tool.

                This is how the tool will be called by the model and in `tool_use` blocks.

              - `allowed_callers: optional array of "direct" or "code_execution_20250825" or "code_execution_20260120" or "code_execution_20260521"`

                - `"direct"`

                - `"code_execution_20250825"`

                - `"code_execution_20260120"`

                - `"code_execution_20260521"`

              - `cache_control: optional BetaCacheControlEphemeral or null`

                Create a cache control breakpoint at this content block.

              - `defer_loading: optional boolean`

                If true, tool will not be included in initial system prompt. Only loaded when returned via tool_reference from tool search.

              - `strict: optional boolean`

                When true, guarantees schema validation on tool names and inputs

            - `BetaMCPToolset object`

              Configuration for a group of tools from an MCP server.

              Allows configuring enabled status and defer_loading for all tools
              from an MCP server, with optional per-tool overrides.

              - `type: "mcp_toolset"`

              - `mcp_server_name: string`

                Name of the MCP server to configure tools for

                minLength: 1, maxLength: 255

              - `cache_control: optional BetaCacheControlEphemeral or null`

                Create a cache control breakpoint at this content block.

              - `configs: optional map[BetaMCPToolConfig] or null`

                Configuration overrides for specific tools, keyed by tool name

                - `defer_loading: optional boolean`

                - `enabled: optional boolean`

              - `default_config: optional BetaMCPToolDefaultConfig`

                Default configuration applied to all tools from this server

                - `defer_loading: optional boolean`

                - `enabled: optional boolean`

              - `tools: optional array of BetaMCPToolParam or null`

                The server's tool listing, pinned: when present, the server is not asked for its tools before sampling and exactly these entries, with `default_config` and `configs` applied, are the toolset's tools. Copy it from the `mcp_tool_listing` block of an earlier response.

                - `input_schema: map[unknown]`

                  The tool's input schema as the MCP server lists it, verbatim.

                - `name: string`

                  The tool's name as the MCP server lists it (not prefixed with the server name).

                  minLength: 1

                - `description: optional string or null`

                  The tool's description as the MCP server lists it.

            - `BetaWaitTool20261101 object`

              The tool that the model calls when it has nothing to do until a running
              tool call has a result.

              Declare it from the first request of a conversation, so that `tools` does not
              change midway. A request must declare it once `messages` holds a `tool_result`
              whose `status` is `running`, or a later result for the same call.

              The API does not wait. After a `wait` call, send your next request when a
              result is ready, or when any `timeout_seconds` in the `wait` call's input or
              your `max_wait_seconds` has passed. In that request, answer the `wait` call
              with a `tool_result` of its own, and send each ready result as a `tool_result`
              with the `tool_use_id` of the call that it belongs to.

              - `type: "wait_20261101"`

              - `name: "wait"`

                Name of the tool.

                This is how the tool will be called by the model and in `tool_use` blocks.

              - `cache_control: optional BetaCacheControlEphemeral or null`

                Create a cache control breakpoint at this content block.

              - `max_wait_seconds: optional number`

                The longest that one wait may last, in seconds. The model is told this limit. The API does not enforce it, so your code must end the wait.

                minimum: 1, maximum: 86400

    - `BetaResponseToolRemovalBlock object`

      An entry of a `compaction` block's `tool_changes`: a tool of the
      request's `tools` (or an MCP tool or toolset) that the compacted range
      withdrew. Send it back unchanged.

      - `type: "tool_removal"`

        default: tool_removal

      - `tool: BetaResponseToolChangeToolReference or BetaResponseToolChangeMCPToolReference or BetaResponseToolChangeMCPToolsetReference`

        A reference to the withdrawn `tools` entry, MCP tool or MCP toolset.

        - `BetaResponseToolChangeToolReference object`

          Reference to a single tool, by the name the model uses to call it, as
          a `compaction` block's `tool_changes` entry reports it: a tool
          declared in `tools` or defined by an earlier `tool_addition` block.
          Send it back unchanged with the block.

        - `BetaResponseToolChangeMCPToolReference object`

          Reference to a single MCP tool, by its server and its name on that
          server, as a `compaction` block's `tool_changes` entry reports it.
          Send it back unchanged with the block.

        - `BetaResponseToolChangeMCPToolsetReference object`

          Reference to every tool in the named MCP server's toolset, as a
          `compaction` block's `tool_changes` entry reports it. Send it back
          unchanged with the block.

### Beta Compaction Block Param

- `BetaCompactionBlockParam object`

  A compaction block containing summary of previous context.

  Users should round-trip these blocks from responses to subsequent requests
  to maintain context across compaction boundaries.

  When content is None, the block represents a failed compaction. The server
  treats these as no-ops. Empty string content is not allowed.

  - `type: "compaction"`

  - `cache_control: optional BetaCacheControlEphemeral or null`

    Create a cache control breakpoint at this content block.

    - `type: "ephemeral"`

    - `ttl: optional "5m" or "1h"`

      The time-to-live for the cache control breakpoint.

      This may be one the following values:

      - `5m`: 5 minutes
      - `1h`: 1 hour

      Defaults to `5m`. See [prompt caching pricing](https://platform.claude.com/docs/en/build-with-claude/prompt-caching?sdk=http) for details.

      - `"5m"`

      - `"1h"`

  - `content: optional string or null`

    Summary of previously compacted content, or null if compaction failed

  - `encrypted_content: optional string or null`

    Opaque metadata from prior compaction, to be round-tripped verbatim

  - `signature: optional string or null`

    The block's signature as returned, to be sent back verbatim

  - `tool_changes: optional array of BetaRequestToolAdditionBlock or BetaRequestToolRemovalBlock or null`

    The tool changes of the compacted range, as the server returned them on this block: the `tool_addition` and `tool_removal` entries that take the request's `tools` to the tool set in effect at the end of the range. Send them back unchanged with the block.

    - `BetaRequestToolAdditionBlock object`

      Mid-conversation directive to make a tool available.

      `tool` is a reference to a tool (or MCP toolset) declared in the
      request's `tools`. Under the `inline-tools-2026-09-15` beta it may
      instead be a reference to a tool defined earlier in `messages`, or a
      `tool_definition` object that carries an inline tool definition in
      `definition` (the same object a `tools` entry holds). An `mcp_toolset`
      definition also requires `mcp-client-2026-09-15` or a later MCP beta. The tool is
      offered to the model from this point in the conversation onward.

      - `type: "tool_addition"`

      - `tool: BetaToolChangeToolReference or BetaToolChangeMCPToolReference or BetaToolChangeMCPToolsetReference or BetaToolChangeToolDefinitionParam`

        - `BetaToolChangeToolReference object`

          Reference to a single tool, by the name the model uses to call it: a
          tool declared in `tools` or defined by an earlier `tool_addition`
          block. Does not accept the composed `{server}_{name}` form the server
          assigns to MCP-resolved tools; use `mcp_tool_reference` or
          `mcp_toolset_reference` for those.

          - `type: "tool_reference"`

          - `name: string`

            pattern: ^[a-zA-Z0-9_-]{1,128}$

        - `BetaToolChangeMCPToolReference object`

          Reference to a single MCP tool by its server and remote name; the
          same `server_name`/`name` pair `mcp_tool_use` carries.

          - `type: "mcp_tool_reference"`

          - `name: string`

          - `server_name: string`

        - `BetaToolChangeMCPToolsetReference object`

          Reference to every tool in the named MCP server's toolset.

          - `type: "mcp_toolset_reference"`

          - `server_name: string`

        - `BetaToolChangeToolDefinitionParam object`

          A tool defined by value: `definition` is a `tools` entry (any kind
          `tools` accepts, an MCP toolset included). An `mcp_toolset` given here
          also requires `mcp-client-2026-09-15` or a later MCP beta.

          - `type: "tool_definition"`

          - `definition: BetaToolUnion`

            - `BetaTool object`

              - `type: optional "custom" or null`

              - `input_schema: object`

                [JSON schema](https://json-schema.org/draft/2020-12) for this tool's input.

                This defines the shape of the `input` that your tool accepts and that the model will produce.

                - `type: "object"`

                - `properties: optional map[unknown] or null`

                - `required: optional array of string or null`

              - `name: string`

                Name of the tool.

                This is how the tool will be called by the model and in `tool_use` blocks.

                minLength: 1, maxLength: 128, pattern: ^[a-zA-Z0-9_-]{1,128}$

              - `allowed_callers: optional array of "direct" or "code_execution_20250825" or "code_execution_20260120" or "code_execution_20260521"`

                - `"direct"`

                - `"code_execution_20250825"`

                - `"code_execution_20260120"`

                - `"code_execution_20260521"`

              - `cache_control: optional BetaCacheControlEphemeral or null`

                Create a cache control breakpoint at this content block.

              - `defer_loading: optional boolean`

                If true, tool will not be included in initial system prompt. Only loaded when returned via tool_reference from tool search.

              - `description: optional string`

                Description of what this tool does.

                Tool descriptions should be as detailed as possible. The more information that the model has about what the tool is and how to use it, the better it will perform. You can use natural language descriptions to reinforce important aspects of the tool input JSON schema.

              - `eager_input_streaming: optional boolean or null`

                Enable eager input streaming for this tool. When true, tool input parameters will be streamed incrementally as they are generated, and types will be inferred on-the-fly rather than buffering the full JSON output. When false, streaming is disabled for this tool even if the fine-grained-tool-streaming beta is active. When null (default), uses the default behavior based on beta headers.

              - `input_examples: optional array of map[unknown]`

              - `strict: optional boolean`

                When true, guarantees schema validation on tool names and inputs

            - `BetaToolBash20241022 object`

              - `type: "bash_20241022"`

              - `name: "bash"`

                Name of the tool.

                This is how the tool will be called by the model and in `tool_use` blocks.

              - `allowed_callers: optional array of "direct" or "code_execution_20250825" or "code_execution_20260120" or "code_execution_20260521"`

                - `"direct"`

                - `"code_execution_20250825"`

                - `"code_execution_20260120"`

                - `"code_execution_20260521"`

              - `cache_control: optional BetaCacheControlEphemeral or null`

                Create a cache control breakpoint at this content block.

              - `defer_loading: optional boolean`

                If true, tool will not be included in initial system prompt. Only loaded when returned via tool_reference from tool search.

              - `input_examples: optional array of map[unknown]`

              - `strict: optional boolean`

                When true, guarantees schema validation on tool names and inputs

            - `BetaToolBash20250124 object`

              - `type: "bash_20250124"`

              - `name: "bash"`

                Name of the tool.

                This is how the tool will be called by the model and in `tool_use` blocks.

              - `allowed_callers: optional array of "direct" or "code_execution_20250825" or "code_execution_20260120" or "code_execution_20260521"`

                - `"direct"`

                - `"code_execution_20250825"`

                - `"code_execution_20260120"`

                - `"code_execution_20260521"`

              - `cache_control: optional BetaCacheControlEphemeral or null`

                Create a cache control breakpoint at this content block.

              - `defer_loading: optional boolean`

                If true, tool will not be included in initial system prompt. Only loaded when returned via tool_reference from tool search.

              - `input_examples: optional array of map[unknown]`

              - `strict: optional boolean`

                When true, guarantees schema validation on tool names and inputs

            - `BetaCodeExecutionTool20250522 object`

              - `type: "code_execution_20250522"`

              - `name: "code_execution"`

                Name of the tool.

                This is how the tool will be called by the model and in `tool_use` blocks.

              - `allowed_callers: optional array of "direct" or "code_execution_20250825" or "code_execution_20260120" or "code_execution_20260521"`

                - `"direct"`

                - `"code_execution_20250825"`

                - `"code_execution_20260120"`

                - `"code_execution_20260521"`

              - `cache_control: optional BetaCacheControlEphemeral or null`

                Create a cache control breakpoint at this content block.

              - `defer_loading: optional boolean`

                If true, tool will not be included in initial system prompt. Only loaded when returned via tool_reference from tool search.

              - `strict: optional boolean`

                When true, guarantees schema validation on tool names and inputs

            - `BetaCodeExecutionTool20250825 object`

              - `type: "code_execution_20250825"`

              - `name: "code_execution"`

                Name of the tool.

                This is how the tool will be called by the model and in `tool_use` blocks.

              - `allowed_callers: optional array of "direct" or "code_execution_20250825" or "code_execution_20260120" or "code_execution_20260521"`

                - `"direct"`

                - `"code_execution_20250825"`

                - `"code_execution_20260120"`

                - `"code_execution_20260521"`

              - `cache_control: optional BetaCacheControlEphemeral or null`

                Create a cache control breakpoint at this content block.

              - `defer_loading: optional boolean`

                If true, tool will not be included in initial system prompt. Only loaded when returned via tool_reference from tool search.

              - `strict: optional boolean`

                When true, guarantees schema validation on tool names and inputs

            - `BetaCodeExecutionTool20260120 object`

              A `tools` entry for the code execution tool, version `code_execution_20260120`. It adds REPL state persistence to version `code_execution_20250825`.

              REPL state persistence applies with programmatic tool calling. With it, the Python interpreter state, such as variable bindings, persists across requests that reuse the container.

              See the [code execution tool guide](https://platform.claude.com/docs/en/agents-and-tools/tool-use/code-execution-tool?sdk=http#tool-versions) to learn what each tool version adds.

              - `type: "code_execution_20260120"`

              - `name: "code_execution"`

                Name of the tool.

                This is how the tool will be called by the model and in `tool_use` blocks.

              - `allowed_callers: optional array of "direct" or "code_execution_20250825" or "code_execution_20260120" or "code_execution_20260521"`

                - `"direct"`

                - `"code_execution_20250825"`

                - `"code_execution_20260120"`

                - `"code_execution_20260521"`

              - `cache_control: optional BetaCacheControlEphemeral or null`

                Create a cache control breakpoint at this content block.

              - `defer_loading: optional boolean`

                If true, tool will not be included in initial system prompt. Only loaded when returned via tool_reference from tool search.

              - `strict: optional boolean`

                When true, guarantees schema validation on tool names and inputs

            - `BetaCodeExecutionTool20260521 object`

              Code execution tool with REPL state persistence.

              - `type: "code_execution_20260521"`

              - `name: "code_execution"`

                Name of the tool.

                This is how the tool will be called by the model and in `tool_use` blocks.

              - `allowed_callers: optional array of "direct" or "code_execution_20250825" or "code_execution_20260120" or "code_execution_20260521"`

                - `"direct"`

                - `"code_execution_20250825"`

                - `"code_execution_20260120"`

                - `"code_execution_20260521"`

              - `cache_control: optional BetaCacheControlEphemeral or null`

                Create a cache control breakpoint at this content block.

              - `defer_loading: optional boolean`

                If true, tool will not be included in initial system prompt. Only loaded when returned via tool_reference from tool search.

              - `strict: optional boolean`

                When true, guarantees schema validation on tool names and inputs

            - `BetaBrowserToolset20260801 object`

              The browser toolset: a single `tools[]` entry (carrying no
              `name`) that declares the browser tool family. The model is served
              the family's tool with any members disabled via `configs` removed
              from its schema.

              - `type: "browser_toolset_20260801"`

              - `cache_control: optional BetaCacheControlEphemeral or null`

                Create a cache control breakpoint at this content block.

              - `configs: optional BetaBrowserToolsetConfigs or null`

                Sparse per-member overrides, keyed by member name. Absent, null, and {} are equivalent; a member's defaults apply wherever its key is absent.

                - `type: optional BetaBrowserTypeConfig or null`

                  `type`'s config overrides.

                  - `defer_loading: optional boolean or null`

                    Defer loading for this member. Must resolve to the same value on every enabled member of the toolset.

                  - `enabled: optional boolean or null`

                    Whether this member is offered to the model. Default is per member, per the toolset's documentation. A member whose enabled resolves false is withheld from the served schema.

                - `close_tab: optional BetaBrowserCloseTabConfig or null`

                  `close_tab`'s config overrides.

                  - `defer_loading: optional boolean or null`

                    Defer loading for this member. Must resolve to the same value on every enabled member of the toolset.

                  - `enabled: optional boolean or null`

                    Whether this member is offered to the model. Default is per member, per the toolset's documentation. A member whose enabled resolves false is withheld from the served schema.

                - `double_click: optional BetaBrowserDoubleClickConfig or null`

                  `double_click`'s config overrides.

                  - `defer_loading: optional boolean or null`

                    Defer loading for this member. Must resolve to the same value on every enabled member of the toolset.

                  - `enabled: optional boolean or null`

                    Whether this member is offered to the model. Default is per member, per the toolset's documentation. A member whose enabled resolves false is withheld from the served schema.

                - `file_upload: optional BetaBrowserFileUploadConfig or null`

                  `file_upload`'s config overrides.

                  - `defer_loading: optional boolean or null`

                    Defer loading for this member. Must resolve to the same value on every enabled member of the toolset.

                  - `enabled: optional boolean or null`

                    Whether this member is offered to the model. Default is per member, per the toolset's documentation. A member whose enabled resolves false is withheld from the served schema.

                - `find: optional BetaBrowserFindConfig or null`

                  `find`'s config overrides.

                  - `defer_loading: optional boolean or null`

                    Defer loading for this member. Must resolve to the same value on every enabled member of the toolset.

                  - `enabled: optional boolean or null`

                    Whether this member is offered to the model. Default is per member, per the toolset's documentation. A member whose enabled resolves false is withheld from the served schema.

                - `form_input: optional BetaBrowserFormInputConfig or null`

                  `form_input`'s config overrides.

                  - `defer_loading: optional boolean or null`

                    Defer loading for this member. Must resolve to the same value on every enabled member of the toolset.

                  - `enabled: optional boolean or null`

                    Whether this member is offered to the model. Default is per member, per the toolset's documentation. A member whose enabled resolves false is withheld from the served schema.

                - `get_page_text: optional BetaBrowserGetPageTextConfig or null`

                  `get_page_text`'s config overrides.

                  - `defer_loading: optional boolean or null`

                    Defer loading for this member. Must resolve to the same value on every enabled member of the toolset.

                  - `enabled: optional boolean or null`

                    Whether this member is offered to the model. Default is per member, per the toolset's documentation. A member whose enabled resolves false is withheld from the served schema.

                - `hold_key: optional BetaBrowserHoldKeyConfig or null`

                  `hold_key`'s config overrides.

                  - `defer_loading: optional boolean or null`

                    Defer loading for this member. Must resolve to the same value on every enabled member of the toolset.

                  - `enabled: optional boolean or null`

                    Whether this member is offered to the model. Default is per member, per the toolset's documentation. A member whose enabled resolves false is withheld from the served schema.

                - `hover: optional BetaBrowserHoverConfig or null`

                  `hover`'s config overrides.

                  - `defer_loading: optional boolean or null`

                    Defer loading for this member. Must resolve to the same value on every enabled member of the toolset.

                  - `enabled: optional boolean or null`

                    Whether this member is offered to the model. Default is per member, per the toolset's documentation. A member whose enabled resolves false is withheld from the served schema.

                - `javascript_exec: optional BetaBrowserJavaScriptExecConfig or null`

                  `javascript_exec`'s config overrides.

                  - `defer_loading: optional boolean or null`

                    Defer loading for this member. Must resolve to the same value on every enabled member of the toolset.

                  - `enabled: optional boolean or null`

                    Whether this member is offered to the model. Default is per member, per the toolset's documentation. A member whose enabled resolves false is withheld from the served schema.

                - `key: optional BetaBrowserKeyConfig or null`

                  `key`'s config overrides.

                  - `defer_loading: optional boolean or null`

                    Defer loading for this member. Must resolve to the same value on every enabled member of the toolset.

                  - `enabled: optional boolean or null`

                    Whether this member is offered to the model. Default is per member, per the toolset's documentation. A member whose enabled resolves false is withheld from the served schema.

                - `left_click: optional BetaBrowserLeftClickConfig or null`

                  `left_click`'s config overrides.

                  - `defer_loading: optional boolean or null`

                    Defer loading for this member. Must resolve to the same value on every enabled member of the toolset.

                  - `enabled: optional boolean or null`

                    Whether this member is offered to the model. Default is per member, per the toolset's documentation. A member whose enabled resolves false is withheld from the served schema.

                - `left_click_drag: optional BetaBrowserLeftClickDragConfig or null`

                  `left_click_drag`'s config overrides.

                  - `defer_loading: optional boolean or null`

                    Defer loading for this member. Must resolve to the same value on every enabled member of the toolset.

                  - `enabled: optional boolean or null`

                    Whether this member is offered to the model. Default is per member, per the toolset's documentation. A member whose enabled resolves false is withheld from the served schema.

                - `left_mouse_down: optional BetaBrowserLeftMouseDownConfig or null`

                  `left_mouse_down`'s config overrides.

                  - `defer_loading: optional boolean or null`

                    Defer loading for this member. Must resolve to the same value on every enabled member of the toolset.

                  - `enabled: optional boolean or null`

                    Whether this member is offered to the model. Default is per member, per the toolset's documentation. A member whose enabled resolves false is withheld from the served schema.

                - `left_mouse_up: optional BetaBrowserLeftMouseUpConfig or null`

                  `left_mouse_up`'s config overrides.

                  - `defer_loading: optional boolean or null`

                    Defer loading for this member. Must resolve to the same value on every enabled member of the toolset.

                  - `enabled: optional boolean or null`

                    Whether this member is offered to the model. Default is per member, per the toolset's documentation. A member whose enabled resolves false is withheld from the served schema.

                - `list_tabs: optional BetaBrowserListTabsConfig or null`

                  `list_tabs`'s config overrides.

                  - `defer_loading: optional boolean or null`

                    Defer loading for this member. Must resolve to the same value on every enabled member of the toolset.

                  - `enabled: optional boolean or null`

                    Whether this member is offered to the model. Default is per member, per the toolset's documentation. A member whose enabled resolves false is withheld from the served schema.

                - `middle_click: optional BetaBrowserMiddleClickConfig or null`

                  `middle_click`'s config overrides.

                  - `defer_loading: optional boolean or null`

                    Defer loading for this member. Must resolve to the same value on every enabled member of the toolset.

                  - `enabled: optional boolean or null`

                    Whether this member is offered to the model. Default is per member, per the toolset's documentation. A member whose enabled resolves false is withheld from the served schema.

                - `mouse_move: optional BetaBrowserMouseMoveConfig or null`

                  `mouse_move`'s config overrides.

                  - `defer_loading: optional boolean or null`

                    Defer loading for this member. Must resolve to the same value on every enabled member of the toolset.

                  - `enabled: optional boolean or null`

                    Whether this member is offered to the model. Default is per member, per the toolset's documentation. A member whose enabled resolves false is withheld from the served schema.

                - `navigate: optional BetaBrowserNavigateConfig or null`

                  `navigate`'s config overrides.

                  - `defer_loading: optional boolean or null`

                    Defer loading for this member. Must resolve to the same value on every enabled member of the toolset.

                  - `enabled: optional boolean or null`

                    Whether this member is offered to the model. Default is per member, per the toolset's documentation. A member whose enabled resolves false is withheld from the served schema.

                - `new_tab: optional BetaBrowserNewTabConfig or null`

                  `new_tab`'s config overrides.

                  - `defer_loading: optional boolean or null`

                    Defer loading for this member. Must resolve to the same value on every enabled member of the toolset.

                  - `enabled: optional boolean or null`

                    Whether this member is offered to the model. Default is per member, per the toolset's documentation. A member whose enabled resolves false is withheld from the served schema.

                - `read_console: optional BetaBrowserReadConsoleConfig or null`

                  `read_console`'s config overrides.

                  - `defer_loading: optional boolean or null`

                    Defer loading for this member. Must resolve to the same value on every enabled member of the toolset.

                  - `enabled: optional boolean or null`

                    Whether this member is offered to the model. Default is per member, per the toolset's documentation. A member whose enabled resolves false is withheld from the served schema.

                - `read_network: optional BetaBrowserReadNetworkConfig or null`

                  `read_network`'s config overrides.

                  - `defer_loading: optional boolean or null`

                    Defer loading for this member. Must resolve to the same value on every enabled member of the toolset.

                  - `enabled: optional boolean or null`

                    Whether this member is offered to the model. Default is per member, per the toolset's documentation. A member whose enabled resolves false is withheld from the served schema.

                - `read_page: optional BetaBrowserReadPageConfig or null`

                  `read_page`'s config overrides.

                  - `defer_loading: optional boolean or null`

                    Defer loading for this member. Must resolve to the same value on every enabled member of the toolset.

                  - `enabled: optional boolean or null`

                    Whether this member is offered to the model. Default is per member, per the toolset's documentation. A member whose enabled resolves false is withheld from the served schema.

                - `right_click: optional BetaBrowserRightClickConfig or null`

                  `right_click`'s config overrides.

                  - `defer_loading: optional boolean or null`

                    Defer loading for this member. Must resolve to the same value on every enabled member of the toolset.

                  - `enabled: optional boolean or null`

                    Whether this member is offered to the model. Default is per member, per the toolset's documentation. A member whose enabled resolves false is withheld from the served schema.

                - `screenshot: optional BetaBrowserScreenshotConfig or null`

                  `screenshot`'s config overrides.

                  - `defer_loading: optional boolean or null`

                    Defer loading for this member. Must resolve to the same value on every enabled member of the toolset.

                  - `enabled: optional boolean or null`

                    Whether this member is offered to the model. Default is per member, per the toolset's documentation. A member whose enabled resolves false is withheld from the served schema.

                - `scroll: optional BetaBrowserScrollConfig or null`

                  `scroll`'s config overrides.

                  - `defer_loading: optional boolean or null`

                    Defer loading for this member. Must resolve to the same value on every enabled member of the toolset.

                  - `enabled: optional boolean or null`

                    Whether this member is offered to the model. Default is per member, per the toolset's documentation. A member whose enabled resolves false is withheld from the served schema.

                - `scroll_to: optional BetaBrowserScrollToConfig or null`

                  `scroll_to`'s config overrides.

                  - `defer_loading: optional boolean or null`

                    Defer loading for this member. Must resolve to the same value on every enabled member of the toolset.

                  - `enabled: optional boolean or null`

                    Whether this member is offered to the model. Default is per member, per the toolset's documentation. A member whose enabled resolves false is withheld from the served schema.

                - `switch_tab: optional BetaBrowserSwitchTabConfig or null`

                  `switch_tab`'s config overrides.

                  - `defer_loading: optional boolean or null`

                    Defer loading for this member. Must resolve to the same value on every enabled member of the toolset.

                  - `enabled: optional boolean or null`

                    Whether this member is offered to the model. Default is per member, per the toolset's documentation. A member whose enabled resolves false is withheld from the served schema.

                - `triple_click: optional BetaBrowserTripleClickConfig or null`

                  `triple_click`'s config overrides.

                  - `defer_loading: optional boolean or null`

                    Defer loading for this member. Must resolve to the same value on every enabled member of the toolset.

                  - `enabled: optional boolean or null`

                    Whether this member is offered to the model. Default is per member, per the toolset's documentation. A member whose enabled resolves false is withheld from the served schema.

                - `wait: optional BetaBrowserWaitConfig or null`

                  `wait`'s config overrides.

                  - `defer_loading: optional boolean or null`

                    Defer loading for this member. Must resolve to the same value on every enabled member of the toolset.

                  - `enabled: optional boolean or null`

                    Whether this member is offered to the model. Default is per member, per the toolset's documentation. A member whose enabled resolves false is withheld from the served schema.

                - `zoom: optional BetaBrowserZoomConfig or null`

                  `zoom`'s config overrides.

                  - `defer_loading: optional boolean or null`

                    Defer loading for this member. Must resolve to the same value on every enabled member of the toolset.

                  - `enabled: optional boolean or null`

                    Whether this member is offered to the model. Default is per member, per the toolset's documentation. A member whose enabled resolves false is withheld from the served schema.

            - `BetaToolComputerUse20241022 object`

              - `type: "computer_20241022"`

              - `display_height_px: number`

                The height of the display in pixels.

                minimum: 1

              - `display_width_px: number`

                The width of the display in pixels.

                minimum: 1

              - `name: "computer"`

                Name of the tool.

                This is how the tool will be called by the model and in `tool_use` blocks.

              - `allowed_callers: optional array of "direct" or "code_execution_20250825" or "code_execution_20260120" or "code_execution_20260521"`

                - `"direct"`

                - `"code_execution_20250825"`

                - `"code_execution_20260120"`

                - `"code_execution_20260521"`

              - `cache_control: optional BetaCacheControlEphemeral or null`

                Create a cache control breakpoint at this content block.

              - `defer_loading: optional boolean`

                If true, tool will not be included in initial system prompt. Only loaded when returned via tool_reference from tool search.

              - `display_number: optional number or null`

                The X11 display number (e.g. 0, 1) for the display.

                minimum: 0

              - `input_examples: optional array of map[unknown]`

              - `strict: optional boolean`

                When true, guarantees schema validation on tool names and inputs

            - `BetaMemoryTool20250818 object`

              - `type: "memory_20250818"`

              - `name: "memory"`

                Name of the tool.

                This is how the tool will be called by the model and in `tool_use` blocks.

              - `allowed_callers: optional array of "direct" or "code_execution_20250825" or "code_execution_20260120" or "code_execution_20260521"`

                - `"direct"`

                - `"code_execution_20250825"`

                - `"code_execution_20260120"`

                - `"code_execution_20260521"`

              - `cache_control: optional BetaCacheControlEphemeral or null`

                Create a cache control breakpoint at this content block.

              - `defer_loading: optional boolean`

                If true, tool will not be included in initial system prompt. Only loaded when returned via tool_reference from tool search.

              - `input_examples: optional array of map[unknown]`

              - `strict: optional boolean`

                When true, guarantees schema validation on tool names and inputs

            - `BetaToolComputerUse20250124 object`

              - `type: "computer_20250124"`

              - `display_height_px: number`

                The height of the display in pixels.

                minimum: 1

              - `display_width_px: number`

                The width of the display in pixels.

                minimum: 1

              - `name: "computer"`

                Name of the tool.

                This is how the tool will be called by the model and in `tool_use` blocks.

              - `allowed_callers: optional array of "direct" or "code_execution_20250825" or "code_execution_20260120" or "code_execution_20260521"`

                - `"direct"`

                - `"code_execution_20250825"`

                - `"code_execution_20260120"`

                - `"code_execution_20260521"`

              - `cache_control: optional BetaCacheControlEphemeral or null`

                Create a cache control breakpoint at this content block.

              - `defer_loading: optional boolean`

                If true, tool will not be included in initial system prompt. Only loaded when returned via tool_reference from tool search.

              - `display_number: optional number or null`

                The X11 display number (e.g. 0, 1) for the display.

                minimum: 0

              - `input_examples: optional array of map[unknown]`

              - `strict: optional boolean`

                When true, guarantees schema validation on tool names and inputs

            - `BetaToolTextEditor20241022 object`

              - `type: "text_editor_20241022"`

              - `name: "str_replace_editor"`

                Name of the tool.

                This is how the tool will be called by the model and in `tool_use` blocks.

              - `allowed_callers: optional array of "direct" or "code_execution_20250825" or "code_execution_20260120" or "code_execution_20260521"`

                - `"direct"`

                - `"code_execution_20250825"`

                - `"code_execution_20260120"`

                - `"code_execution_20260521"`

              - `cache_control: optional BetaCacheControlEphemeral or null`

                Create a cache control breakpoint at this content block.

              - `defer_loading: optional boolean`

                If true, tool will not be included in initial system prompt. Only loaded when returned via tool_reference from tool search.

              - `input_examples: optional array of map[unknown]`

              - `strict: optional boolean`

                When true, guarantees schema validation on tool names and inputs

            - `BetaToolComputerUse20251124 object`

              - `type: "computer_20251124"`

              - `display_height_px: number`

                The height of the display in pixels.

                minimum: 1

              - `display_width_px: number`

                The width of the display in pixels.

                minimum: 1

              - `name: "computer"`

                Name of the tool.

                This is how the tool will be called by the model and in `tool_use` blocks.

              - `allowed_callers: optional array of "direct" or "code_execution_20250825" or "code_execution_20260120" or "code_execution_20260521"`

                - `"direct"`

                - `"code_execution_20250825"`

                - `"code_execution_20260120"`

                - `"code_execution_20260521"`

              - `cache_control: optional BetaCacheControlEphemeral or null`

                Create a cache control breakpoint at this content block.

              - `defer_loading: optional boolean`

                If true, tool will not be included in initial system prompt. Only loaded when returned via tool_reference from tool search.

              - `display_number: optional number or null`

                The X11 display number (e.g. 0, 1) for the display.

                minimum: 0

              - `enable_zoom: optional boolean`

                Whether to enable an action to take a zoomed-in screenshot of the screen.

              - `input_examples: optional array of map[unknown]`

              - `strict: optional boolean`

                When true, guarantees schema validation on tool names and inputs

            - `BetaComputerToolset20260801 object`

              The computer toolset: a single `tools[]` entry (carrying no
              `name`) that declares the computer tool family. The model is
              served the family's tool with any members disabled via `configs`
              removed from its schema. Every member is enabled by default, zoom
              included. The single-tool options `display_number` and
              `enable_zoom` are not fields of a toolset entry — it carries only
              `type`, `configs`, and `cache_control`; zoom is controlled
              via `configs.zoom.enabled`.

              - `type: "computer_toolset_20260801"`

              - `cache_control: optional BetaCacheControlEphemeral or null`

                Create a cache control breakpoint at this content block.

              - `configs: optional BetaComputerToolsetConfigs or null`

                Sparse per-member overrides, keyed by member name. Absent, null, and {} are equivalent; a member's defaults apply wherever its key is absent.

                - `type: optional BetaComputerTypeConfig or null`

                  `type`'s config overrides.

                  - `defer_loading: optional boolean or null`

                    Defer loading for this member. Must resolve to the same value on every enabled member of the toolset.

                  - `enabled: optional boolean or null`

                    Whether this member is offered to the model. Default is per member, per the toolset's documentation. A member whose enabled resolves false is withheld from the served schema.

                - `cursor_position: optional BetaComputerCursorPositionConfig or null`

                  `cursor_position`'s config overrides.

                  - `defer_loading: optional boolean or null`

                    Defer loading for this member. Must resolve to the same value on every enabled member of the toolset.

                  - `enabled: optional boolean or null`

                    Whether this member is offered to the model. Default is per member, per the toolset's documentation. A member whose enabled resolves false is withheld from the served schema.

                - `double_click: optional BetaComputerDoubleClickConfig or null`

                  `double_click`'s config overrides.

                  - `defer_loading: optional boolean or null`

                    Defer loading for this member. Must resolve to the same value on every enabled member of the toolset.

                  - `enabled: optional boolean or null`

                    Whether this member is offered to the model. Default is per member, per the toolset's documentation. A member whose enabled resolves false is withheld from the served schema.

                - `hold_key: optional BetaComputerHoldKeyConfig or null`

                  `hold_key`'s config overrides.

                  - `defer_loading: optional boolean or null`

                    Defer loading for this member. Must resolve to the same value on every enabled member of the toolset.

                  - `enabled: optional boolean or null`

                    Whether this member is offered to the model. Default is per member, per the toolset's documentation. A member whose enabled resolves false is withheld from the served schema.

                - `key: optional BetaComputerKeyConfig or null`

                  `key`'s config overrides.

                  - `defer_loading: optional boolean or null`

                    Defer loading for this member. Must resolve to the same value on every enabled member of the toolset.

                  - `enabled: optional boolean or null`

                    Whether this member is offered to the model. Default is per member, per the toolset's documentation. A member whose enabled resolves false is withheld from the served schema.

                - `left_click: optional BetaComputerLeftClickConfig or null`

                  `left_click`'s config overrides.

                  - `defer_loading: optional boolean or null`

                    Defer loading for this member. Must resolve to the same value on every enabled member of the toolset.

                  - `enabled: optional boolean or null`

                    Whether this member is offered to the model. Default is per member, per the toolset's documentation. A member whose enabled resolves false is withheld from the served schema.

                - `left_click_drag: optional BetaComputerLeftClickDragConfig or null`

                  `left_click_drag`'s config overrides.

                  - `defer_loading: optional boolean or null`

                    Defer loading for this member. Must resolve to the same value on every enabled member of the toolset.

                  - `enabled: optional boolean or null`

                    Whether this member is offered to the model. Default is per member, per the toolset's documentation. A member whose enabled resolves false is withheld from the served schema.

                - `left_mouse_down: optional BetaComputerLeftMouseDownConfig or null`

                  `left_mouse_down`'s config overrides.

                  - `defer_loading: optional boolean or null`

                    Defer loading for this member. Must resolve to the same value on every enabled member of the toolset.

                  - `enabled: optional boolean or null`

                    Whether this member is offered to the model. Default is per member, per the toolset's documentation. A member whose enabled resolves false is withheld from the served schema.

                - `left_mouse_up: optional BetaComputerLeftMouseUpConfig or null`

                  `left_mouse_up`'s config overrides.

                  - `defer_loading: optional boolean or null`

                    Defer loading for this member. Must resolve to the same value on every enabled member of the toolset.

                  - `enabled: optional boolean or null`

                    Whether this member is offered to the model. Default is per member, per the toolset's documentation. A member whose enabled resolves false is withheld from the served schema.

                - `middle_click: optional BetaComputerMiddleClickConfig or null`

                  `middle_click`'s config overrides.

                  - `defer_loading: optional boolean or null`

                    Defer loading for this member. Must resolve to the same value on every enabled member of the toolset.

                  - `enabled: optional boolean or null`

                    Whether this member is offered to the model. Default is per member, per the toolset's documentation. A member whose enabled resolves false is withheld from the served schema.

                - `mouse_move: optional BetaComputerMouseMoveConfig or null`

                  `mouse_move`'s config overrides.

                  - `defer_loading: optional boolean or null`

                    Defer loading for this member. Must resolve to the same value on every enabled member of the toolset.

                  - `enabled: optional boolean or null`

                    Whether this member is offered to the model. Default is per member, per the toolset's documentation. A member whose enabled resolves false is withheld from the served schema.

                - `right_click: optional BetaComputerRightClickConfig or null`

                  `right_click`'s config overrides.

                  - `defer_loading: optional boolean or null`

                    Defer loading for this member. Must resolve to the same value on every enabled member of the toolset.

                  - `enabled: optional boolean or null`

                    Whether this member is offered to the model. Default is per member, per the toolset's documentation. A member whose enabled resolves false is withheld from the served schema.

                - `screenshot: optional BetaComputerScreenshotConfig or null`

                  `screenshot`'s config overrides.

                  - `defer_loading: optional boolean or null`

                    Defer loading for this member. Must resolve to the same value on every enabled member of the toolset.

                  - `enabled: optional boolean or null`

                    Whether this member is offered to the model. Default is per member, per the toolset's documentation. A member whose enabled resolves false is withheld from the served schema.

                - `scroll: optional BetaComputerScrollConfig or null`

                  `scroll`'s config overrides.

                  - `defer_loading: optional boolean or null`

                    Defer loading for this member. Must resolve to the same value on every enabled member of the toolset.

                  - `enabled: optional boolean or null`

                    Whether this member is offered to the model. Default is per member, per the toolset's documentation. A member whose enabled resolves false is withheld from the served schema.

                - `triple_click: optional BetaComputerTripleClickConfig or null`

                  `triple_click`'s config overrides.

                  - `defer_loading: optional boolean or null`

                    Defer loading for this member. Must resolve to the same value on every enabled member of the toolset.

                  - `enabled: optional boolean or null`

                    Whether this member is offered to the model. Default is per member, per the toolset's documentation. A member whose enabled resolves false is withheld from the served schema.

                - `wait: optional BetaComputerWaitConfig or null`

                  `wait`'s config overrides.

                  - `defer_loading: optional boolean or null`

                    Defer loading for this member. Must resolve to the same value on every enabled member of the toolset.

                  - `enabled: optional boolean or null`

                    Whether this member is offered to the model. Default is per member, per the toolset's documentation. A member whose enabled resolves false is withheld from the served schema.

                - `zoom: optional BetaComputerZoomConfig or null`

                  `zoom`'s config overrides.

                  - `defer_loading: optional boolean or null`

                    Defer loading for this member. Must resolve to the same value on every enabled member of the toolset.

                  - `enabled: optional boolean or null`

                    Whether this member is offered to the model. Default is per member, per the toolset's documentation. A member whose enabled resolves false is withheld from the served schema.

            - `BetaToolTextEditor20250124 object`

              - `type: "text_editor_20250124"`

              - `name: "str_replace_editor"`

                Name of the tool.

                This is how the tool will be called by the model and in `tool_use` blocks.

              - `allowed_callers: optional array of "direct" or "code_execution_20250825" or "code_execution_20260120" or "code_execution_20260521"`

                - `"direct"`

                - `"code_execution_20250825"`

                - `"code_execution_20260120"`

                - `"code_execution_20260521"`

              - `cache_control: optional BetaCacheControlEphemeral or null`

                Create a cache control breakpoint at this content block.

              - `defer_loading: optional boolean`

                If true, tool will not be included in initial system prompt. Only loaded when returned via tool_reference from tool search.

              - `input_examples: optional array of map[unknown]`

              - `strict: optional boolean`

                When true, guarantees schema validation on tool names and inputs

            - `BetaToolTextEditor20250429 object`

              - `type: "text_editor_20250429"`

              - `name: "str_replace_based_edit_tool"`

                Name of the tool.

                This is how the tool will be called by the model and in `tool_use` blocks.

              - `allowed_callers: optional array of "direct" or "code_execution_20250825" or "code_execution_20260120" or "code_execution_20260521"`

                - `"direct"`

                - `"code_execution_20250825"`

                - `"code_execution_20260120"`

                - `"code_execution_20260521"`

              - `cache_control: optional BetaCacheControlEphemeral or null`

                Create a cache control breakpoint at this content block.

              - `defer_loading: optional boolean`

                If true, tool will not be included in initial system prompt. Only loaded when returned via tool_reference from tool search.

              - `input_examples: optional array of map[unknown]`

              - `strict: optional boolean`

                When true, guarantees schema validation on tool names and inputs

            - `BetaToolTextEditor20250728 object`

              - `type: "text_editor_20250728"`

              - `name: "str_replace_based_edit_tool"`

                Name of the tool.

                This is how the tool will be called by the model and in `tool_use` blocks.

              - `allowed_callers: optional array of "direct" or "code_execution_20250825" or "code_execution_20260120" or "code_execution_20260521"`

                - `"direct"`

                - `"code_execution_20250825"`

                - `"code_execution_20260120"`

                - `"code_execution_20260521"`

              - `cache_control: optional BetaCacheControlEphemeral or null`

                Create a cache control breakpoint at this content block.

              - `defer_loading: optional boolean`

                If true, tool will not be included in initial system prompt. Only loaded when returned via tool_reference from tool search.

              - `input_examples: optional array of map[unknown]`

              - `max_characters: optional number or null`

                Maximum number of characters to display when viewing a file. If not specified, defaults to displaying the full file.

                minimum: 1

              - `strict: optional boolean`

                When true, guarantees schema validation on tool names and inputs

            - `BetaWebSearchTool20250305 object`

              - `type: "web_search_20250305"`

              - `name: "web_search"`

                Name of the tool.

                This is how the tool will be called by the model and in `tool_use` blocks.

              - `allowed_callers: optional array of "direct" or "code_execution_20250825" or "code_execution_20260120" or "code_execution_20260521"`

                - `"direct"`

                - `"code_execution_20250825"`

                - `"code_execution_20260120"`

                - `"code_execution_20260521"`

              - `allowed_domains: optional array of string or null`

                If provided, only these domains will be included in results. Cannot be used alongside `blocked_domains`.

              - `blocked_domains: optional array of string or null`

                If provided, these domains will never appear in results. Cannot be used alongside `allowed_domains`.

              - `cache_control: optional BetaCacheControlEphemeral or null`

                Create a cache control breakpoint at this content block.

              - `defer_loading: optional boolean`

                If true, tool will not be included in initial system prompt. Only loaded when returned via tool_reference from tool search.

              - `max_uses: optional number or null`

                Maximum number of times the tool can be used in the API request.

                minimum: 1

              - `strict: optional boolean`

                When true, guarantees schema validation on tool names and inputs

              - `user_location: optional BetaUserLocation or null`

                Parameters for the user's location. Used to provide more relevant search results.

                - `type: "approximate"`

                - `city: optional string or null`

                  The city of the user.

                  minLength: 1, maxLength: 255

                - `country: optional string or null`

                  The two letter [ISO country code](https://en.wikipedia.org/wiki/ISO_3166-1_alpha-2) of the user.

                  minLength: 2, maxLength: 2

                - `region: optional string or null`

                  The region of the user.

                  minLength: 1, maxLength: 255

                - `timezone: optional string or null`

                  The [IANA timezone](https://nodatime.org/TimeZones) of the user.

                  minLength: 1, maxLength: 255

            - `BetaWebFetchTool20250910 object`

              - `type: "web_fetch_20250910"`

              - `name: "web_fetch"`

                Name of the tool.

                This is how the tool will be called by the model and in `tool_use` blocks.

              - `allowed_callers: optional array of "direct" or "code_execution_20250825" or "code_execution_20260120" or "code_execution_20260521"`

                - `"direct"`

                - `"code_execution_20250825"`

                - `"code_execution_20260120"`

                - `"code_execution_20260521"`

              - `allowed_domains: optional array of string or null`

                List of domains to allow fetching from

              - `blocked_domains: optional array of string or null`

                List of domains to block fetching from

              - `cache_control: optional BetaCacheControlEphemeral or null`

                Create a cache control breakpoint at this content block.

              - `citations: optional BetaCitationsConfigParam or null`

                Citations configuration for fetched documents. Citations are disabled by default.

                - `enabled: optional boolean`

              - `defer_loading: optional boolean`

                If true, tool will not be included in initial system prompt. Only loaded when returned via tool_reference from tool search.

              - `max_content_tokens: optional number or null`

                Maximum number of tokens used by including web page text content in the context. The limit is approximate and does not apply to binary content such as PDFs.

                minimum: 1

              - `max_uses: optional number or null`

                Maximum number of times the tool can be used in the API request.

                minimum: 1

              - `strict: optional boolean`

                When true, guarantees schema validation on tool names and inputs

              - `url_sources: optional BetaWebFetchURLSources or null`

                Which sources contribute to the set of URLs the tool may fetch. Omitted means every source.

                - `client_tool_results: optional BetaWebFetchURLSourceAll or BetaWebFetchURLSourceNone or BetaWebFetchURLSourceOnly or BetaWebFetchURLSourceExcept`

                  Which client tools' results contribute fetchable URLs: "all", "none", or an only or except list of client tool names from tools[].

                  - `BetaWebFetchURLSourceAll object`

                    The `url_sources` variant under which a source contributes in
                    full: every result of the tool filter's source, or all user input.

                    - `type: "all"`

                  - `BetaWebFetchURLSourceNone object`

                    The `url_sources` variant under which a source contributes nothing:
                    no result of the tool filter's source, or no user input.

                    - `type: "none"`

                  - `BetaWebFetchURLSourceOnly object`

                    The tool filter variant under which only the named tools' results
                    contribute.

                    - `type: "only"`

                    - `tools: array of BetaWebFetchURLSourceToolReference`

                      - `type: "tool_reference"`

                      - `name: string`

                  - `BetaWebFetchURLSourceExcept object`

                    The tool filter variant under which every result but the named
                    tools' contributes.

                    - `type: "except"`

                    - `tools: array of BetaWebFetchURLSourceToolReference`

                      - `type: "tool_reference"`

                      - `name: string`

                - `server_tool_results: optional BetaWebFetchURLSourceAll or BetaWebFetchURLSourceNone or BetaWebFetchURLSourceOnly or BetaWebFetchURLSourceExcept`

                  Which server tools' results contribute fetchable URLs: "all", "none", or an only or except list of server tool names from tools[]; only web_search and web_fetch results ever contribute.

                  - `BetaWebFetchURLSourceAll object`

                    The `url_sources` variant under which a source contributes in
                    full: every result of the tool filter's source, or all user input.

                  - `BetaWebFetchURLSourceNone object`

                    The `url_sources` variant under which a source contributes nothing:
                    no result of the tool filter's source, or no user input.

                  - `BetaWebFetchURLSourceOnly object`

                    The tool filter variant under which only the named tools' results
                    contribute.

                  - `BetaWebFetchURLSourceExcept object`

                    The tool filter variant under which every result but the named
                    tools' contributes.

                - `user_input: optional BetaWebFetchURLSourceAll or BetaWebFetchURLSourceNone`

                  Whether URLs in user messages are fetchable: "all" or "none".

                  - `BetaWebFetchURLSourceAll object`

                    The `url_sources` variant under which a source contributes in
                    full: every result of the tool filter's source, or all user input.

                  - `BetaWebFetchURLSourceNone object`

                    The `url_sources` variant under which a source contributes nothing:
                    no result of the tool filter's source, or no user input.

            - `BetaWebSearchTool20260209 object`

              - `type: "web_search_20260209"`

              - `name: "web_search"`

                Name of the tool.

                This is how the tool will be called by the model and in `tool_use` blocks.

              - `allowed_callers: optional array of "direct" or "code_execution_20250825" or "code_execution_20260120" or "code_execution_20260521"`

                - `"direct"`

                - `"code_execution_20250825"`

                - `"code_execution_20260120"`

                - `"code_execution_20260521"`

              - `allowed_domains: optional array of string or null`

                If provided, only these domains will be included in results. Cannot be used alongside `blocked_domains`.

              - `blocked_domains: optional array of string or null`

                If provided, these domains will never appear in results. Cannot be used alongside `allowed_domains`.

              - `cache_control: optional BetaCacheControlEphemeral or null`

                Create a cache control breakpoint at this content block.

              - `defer_loading: optional boolean`

                If true, tool will not be included in initial system prompt. Only loaded when returned via tool_reference from tool search.

              - `max_uses: optional number or null`

                Maximum number of times the tool can be used in the API request.

                minimum: 1

              - `strict: optional boolean`

                When true, guarantees schema validation on tool names and inputs

              - `user_location: optional BetaUserLocation or null`

                Parameters for the user's location. Used to provide more relevant search results.

            - `BetaWebFetchTool20260209 object`

              - `type: "web_fetch_20260209"`

              - `name: "web_fetch"`

                Name of the tool.

                This is how the tool will be called by the model and in `tool_use` blocks.

              - `allowed_callers: optional array of "direct" or "code_execution_20250825" or "code_execution_20260120" or "code_execution_20260521"`

                - `"direct"`

                - `"code_execution_20250825"`

                - `"code_execution_20260120"`

                - `"code_execution_20260521"`

              - `allowed_domains: optional array of string or null`

                List of domains to allow fetching from

              - `blocked_domains: optional array of string or null`

                List of domains to block fetching from

              - `cache_control: optional BetaCacheControlEphemeral or null`

                Create a cache control breakpoint at this content block.

              - `citations: optional BetaCitationsConfigParam or null`

                Citations configuration for fetched documents. Citations are disabled by default.

              - `defer_loading: optional boolean`

                If true, tool will not be included in initial system prompt. Only loaded when returned via tool_reference from tool search.

              - `max_content_tokens: optional number or null`

                Maximum number of tokens used by including web page text content in the context. The limit is approximate and does not apply to binary content such as PDFs.

                minimum: 1

              - `max_uses: optional number or null`

                Maximum number of times the tool can be used in the API request.

                minimum: 1

              - `strict: optional boolean`

                When true, guarantees schema validation on tool names and inputs

              - `url_sources: optional BetaWebFetchURLSources or null`

                Which sources contribute to the set of URLs the tool may fetch. Omitted means every source.

            - `BetaWebFetchTool20260309 object`

              Web fetch tool with use_cache parameter for bypassing cached content.

              - `type: "web_fetch_20260309"`

              - `name: "web_fetch"`

                Name of the tool.

                This is how the tool will be called by the model and in `tool_use` blocks.

              - `allowed_callers: optional array of "direct" or "code_execution_20250825" or "code_execution_20260120" or "code_execution_20260521"`

                - `"direct"`

                - `"code_execution_20250825"`

                - `"code_execution_20260120"`

                - `"code_execution_20260521"`

              - `allowed_domains: optional array of string or null`

                List of domains to allow fetching from

              - `blocked_domains: optional array of string or null`

                List of domains to block fetching from

              - `cache_control: optional BetaCacheControlEphemeral or null`

                Create a cache control breakpoint at this content block.

              - `citations: optional BetaCitationsConfigParam or null`

                Citations configuration for fetched documents. Citations are disabled by default.

              - `defer_loading: optional boolean`

                If true, tool will not be included in initial system prompt. Only loaded when returned via tool_reference from tool search.

              - `max_content_tokens: optional number or null`

                Maximum number of tokens used by including web page text content in the context. The limit is approximate and does not apply to binary content such as PDFs.

                minimum: 1

              - `max_uses: optional number or null`

                Maximum number of times the tool can be used in the API request.

                minimum: 1

              - `strict: optional boolean`

                When true, guarantees schema validation on tool names and inputs

              - `url_sources: optional BetaWebFetchURLSources or null`

                Which sources contribute to the set of URLs the tool may fetch. Omitted means every source.

              - `use_cache: optional boolean`

                Whether to use cached content. Set to false to bypass the cache and fetch fresh content. Only set to false when the user explicitly requests fresh content or when fetching rapidly-changing sources.

            - `BetaWebSearchTool20260318 object`

              - `type: "web_search_20260318"`

              - `name: "web_search"`

                Name of the tool.

                This is how the tool will be called by the model and in `tool_use` blocks.

              - `allowed_callers: optional array of "direct" or "code_execution_20250825" or "code_execution_20260120" or "code_execution_20260521"`

                - `"direct"`

                - `"code_execution_20250825"`

                - `"code_execution_20260120"`

                - `"code_execution_20260521"`

              - `allowed_domains: optional array of string or null`

                If provided, only these domains will be included in results. Cannot be used alongside `blocked_domains`.

              - `blocked_domains: optional array of string or null`

                If provided, these domains will never appear in results. Cannot be used alongside `allowed_domains`.

              - `cache_control: optional BetaCacheControlEphemeral or null`

                Create a cache control breakpoint at this content block.

              - `defer_loading: optional boolean`

                If true, tool will not be included in initial system prompt. Only loaded when returned via tool_reference from tool search.

              - `max_uses: optional number or null`

                Maximum number of times the tool can be used in the API request.

                minimum: 1

              - `response_inclusion: optional "full" or "excluded"`

                How this tool's result blocks appear in the API response when the result was consumed by a completed code_execution call in the same turn. 'full' returns the complete content (default). 'excluded' drops the nested server_tool_use and result block pair entirely. Results from direct calls, or from code_execution calls that paused before completing, are always returned in full so they can be sent back on the next turn.

                - `"full"`

                - `"excluded"`

              - `strict: optional boolean`

                When true, guarantees schema validation on tool names and inputs

              - `user_location: optional BetaUserLocation or null`

                Parameters for the user's location. Used to provide more relevant search results.

            - `BetaWebFetchTool20260318 object`

              - `type: "web_fetch_20260318"`

              - `name: "web_fetch"`

                Name of the tool.

                This is how the tool will be called by the model and in `tool_use` blocks.

              - `allowed_callers: optional array of "direct" or "code_execution_20250825" or "code_execution_20260120" or "code_execution_20260521"`

                - `"direct"`

                - `"code_execution_20250825"`

                - `"code_execution_20260120"`

                - `"code_execution_20260521"`

              - `allowed_domains: optional array of string or null`

                List of domains to allow fetching from

              - `blocked_domains: optional array of string or null`

                List of domains to block fetching from

              - `cache_control: optional BetaCacheControlEphemeral or null`

                Create a cache control breakpoint at this content block.

              - `citations: optional BetaCitationsConfigParam or null`

                Citations configuration for fetched documents. Citations are disabled by default.

              - `defer_loading: optional boolean`

                If true, tool will not be included in initial system prompt. Only loaded when returned via tool_reference from tool search.

              - `max_content_tokens: optional number or null`

                Maximum number of tokens used by including web page text content in the context. The limit is approximate and does not apply to binary content such as PDFs.

                minimum: 1

              - `max_uses: optional number or null`

                Maximum number of times the tool can be used in the API request.

                minimum: 1

              - `response_inclusion: optional "full" or "excluded"`

                How this tool's result blocks appear in the API response when the result was consumed by a completed code_execution call in the same turn. 'full' returns the complete content (default). 'excluded' drops the nested server_tool_use and result block pair entirely. Results from direct calls, or from code_execution calls that paused before completing, are always returned in full so they can be sent back on the next turn.

                - `"full"`

                - `"excluded"`

              - `strict: optional boolean`

                When true, guarantees schema validation on tool names and inputs

              - `url_sources: optional BetaWebFetchURLSources or null`

                Which sources contribute to the set of URLs the tool may fetch. Omitted means every source.

              - `use_cache: optional boolean`

                Whether to use cached content. Set to false to bypass the cache and fetch fresh content. Only set to false when the user explicitly requests fresh content or when fetching rapidly-changing sources.

            - `BetaAdvisorTool20260301 object`

              - `type: "advisor_20260301"`

              - `model: Model`

                The model that will complete your prompt.

                See [models](https://docs.anthropic.com/en/docs/models-overview) for additional details and options.

                - `"claude-opus-5-6"`

                  Powerful intelligence for coding, knowledge work, and long-running agents

                - `"claude-sonnet-5-6"`

                  Efficient model for coding and agents

                - `"claude-fable-5-2"`

                  Built for the most ambitious work in coding, enterprise workflows, and the sciences

                - `"claude-mythos-5-2"`

                  Built for the most demanding cybersecurity and life sciences research, available through verification programs

                - `"claude-haiku-5-5"`

                  Fastest model for high-volume, real-time tasks

                - `"claude-sonnet-5-5"`

                  Efficient model for coding and agents

                - `"claude-fable-5-1"`

                  Frontier intelligence for ambitious tasks across coding, scientific discovery, and enterprise workflows

                - `"claude-opus-5-5"`

                  Powerful intelligence for coding, knowledge work, and long-running agents

                - `"claude-mythos-5-1"`

                  Our most capable model for cybersecurity and biology research, available through trusted access programs

                - `"claude-sonnet-5"`

                  Efficient model for coding and agents

                - `"claude-fable-5"`

                  Next generation of intelligence for the hardest knowledge work and coding problems

                - `"claude-mythos-5"`

                  Most capable model for cybersecurity and biology research

                - `"claude-opus-5"`

                  Powerful intelligence for long-running agents and coding

                - `"claude-opus-4-8"`

                  Powerful intelligence for long-running agents and coding

                - `"claude-opus-4-7"`

                  Powerful intelligence for long-running agents and coding

                - `"claude-opus-4-6"`

                  Powerful intelligence for long-running agents and coding

                - `"claude-sonnet-4-6"`

                  Best combination of speed and intelligence

                - `"claude-haiku-4-5"`

                - `"claude-haiku-4-5-20251001"`

                - `"claude-opus-4-5"`

                  **Deprecated**: Will reach end-of-life on January 22, 2027. Please migrate to claude-opus-5-5. Visit https://docs.anthropic.com/en/docs/resources/model-deprecations for more information.

                  Powerful intelligence for long-running agents and coding

                - `"claude-opus-4-5-20251101"`

                  **Deprecated**: Will reach end-of-life on January 22, 2027. Please migrate to claude-opus-5-5. Visit https://docs.anthropic.com/en/docs/resources/model-deprecations for more information.

                  Powerful intelligence for long-running agents and coding

                - `string`

              - `name: "advisor"`

                Name of the tool.

                This is how the tool will be called by the model and in `tool_use` blocks.

              - `allowed_callers: optional array of "direct" or "code_execution_20250825" or "code_execution_20260120" or "code_execution_20260521"`

                - `"direct"`

                - `"code_execution_20250825"`

                - `"code_execution_20260120"`

                - `"code_execution_20260521"`

              - `cache_control: optional BetaCacheControlEphemeral or null`

                Create a cache control breakpoint at this content block.

              - `caching: optional BetaCacheControlEphemeral or null`

                Caching for the advisor's own prompt. When set, each advisor call writes a cache entry at the given TTL so subsequent calls in the same conversation read the stable prefix. When omitted, the advisor prompt is not cached.

              - `defer_loading: optional boolean`

                If true, tool will not be included in initial system prompt. Only loaded when returned via tool_reference from tool search.

              - `max_tokens: optional number or null`

                Bounds the advisor's total output (thinking + text) per call. When the advisor hits this cap, the returned advisor_result or advisor_redacted_result block carries stop_reason='max_tokens', and a truncation note is appended to the advice text the worker model sees (inside the encrypted blob in redacted mode). When set, the API also passes the advisor its remaining-token budget, so the advisor shapes its output toward the cap. When omitted, the advisor model's default output cap applies and the API doesn't pass a budget.

                minimum: 1024

              - `max_uses: optional number or null`

                Maximum number of times the tool can be used in the API request.

                minimum: 1

              - `strict: optional boolean`

                When true, guarantees schema validation on tool names and inputs

            - `BetaToolSearchToolBM25_20251119 object`

              - `type: "tool_search_tool_bm25_20251119" or "tool_search_tool_bm25"`

                - `"tool_search_tool_bm25_20251119"`

                - `"tool_search_tool_bm25"`

              - `name: "tool_search_tool_bm25"`

                Name of the tool.

                This is how the tool will be called by the model and in `tool_use` blocks.

              - `allowed_callers: optional array of "direct" or "code_execution_20250825" or "code_execution_20260120" or "code_execution_20260521"`

                - `"direct"`

                - `"code_execution_20250825"`

                - `"code_execution_20260120"`

                - `"code_execution_20260521"`

              - `cache_control: optional BetaCacheControlEphemeral or null`

                Create a cache control breakpoint at this content block.

              - `defer_loading: optional boolean`

                If true, tool will not be included in initial system prompt. Only loaded when returned via tool_reference from tool search.

              - `strict: optional boolean`

                When true, guarantees schema validation on tool names and inputs

            - `BetaToolSearchToolRegex20251119 object`

              - `type: "tool_search_tool_regex_20251119" or "tool_search_tool_regex"`

                - `"tool_search_tool_regex_20251119"`

                - `"tool_search_tool_regex"`

              - `name: "tool_search_tool_regex"`

                Name of the tool.

                This is how the tool will be called by the model and in `tool_use` blocks.

              - `allowed_callers: optional array of "direct" or "code_execution_20250825" or "code_execution_20260120" or "code_execution_20260521"`

                - `"direct"`

                - `"code_execution_20250825"`

                - `"code_execution_20260120"`

                - `"code_execution_20260521"`

              - `cache_control: optional BetaCacheControlEphemeral or null`

                Create a cache control breakpoint at this content block.

              - `defer_loading: optional boolean`

                If true, tool will not be included in initial system prompt. Only loaded when returned via tool_reference from tool search.

              - `strict: optional boolean`

                When true, guarantees schema validation on tool names and inputs

            - `BetaMCPToolset object`

              Configuration for a group of tools from an MCP server.

              Allows configuring enabled status and defer_loading for all tools
              from an MCP server, with optional per-tool overrides.

              - `type: "mcp_toolset"`

              - `mcp_server_name: string`

                Name of the MCP server to configure tools for

                minLength: 1, maxLength: 255

              - `cache_control: optional BetaCacheControlEphemeral or null`

                Create a cache control breakpoint at this content block.

              - `configs: optional map[BetaMCPToolConfig] or null`

                Configuration overrides for specific tools, keyed by tool name

                - `defer_loading: optional boolean`

                - `enabled: optional boolean`

              - `default_config: optional BetaMCPToolDefaultConfig`

                Default configuration applied to all tools from this server

                - `defer_loading: optional boolean`

                - `enabled: optional boolean`

              - `tools: optional array of BetaMCPToolParam or null`

                The server's tool listing, pinned: when present, the server is not asked for its tools before sampling and exactly these entries, with `default_config` and `configs` applied, are the toolset's tools. Copy it from the `mcp_tool_listing` block of an earlier response.

                - `input_schema: map[unknown]`

                  The tool's input schema as the MCP server lists it, verbatim.

                - `name: string`

                  The tool's name as the MCP server lists it (not prefixed with the server name).

                  minLength: 1

                - `description: optional string or null`

                  The tool's description as the MCP server lists it.

            - `BetaWaitTool20261101 object`

              The tool that the model calls when it has nothing to do until a running
              tool call has a result.

              Declare it from the first request of a conversation, so that `tools` does not
              change midway. A request must declare it once `messages` holds a `tool_result`
              whose `status` is `running`, or a later result for the same call.

              The API does not wait. After a `wait` call, send your next request when a
              result is ready, or when any `timeout_seconds` in the `wait` call's input or
              your `max_wait_seconds` has passed. In that request, answer the `wait` call
              with a `tool_result` of its own, and send each ready result as a `tool_result`
              with the `tool_use_id` of the call that it belongs to.

              - `type: "wait_20261101"`

              - `name: "wait"`

                Name of the tool.

                This is how the tool will be called by the model and in `tool_use` blocks.

              - `cache_control: optional BetaCacheControlEphemeral or null`

                Create a cache control breakpoint at this content block.

              - `max_wait_seconds: optional number`

                The longest that one wait may last, in seconds. The model is told this limit. The API does not enforce it, so your code must end the wait.

                minimum: 1, maximum: 86400

      - `cache_control: optional BetaCacheControlEphemeral or null`

        Create a cache control breakpoint at this content block.

    - `BetaRequestToolRemovalBlock object`

      Mid-conversation directive to withdraw a tool.

      `tool` references a tool (or MCP toolset) by name: one declared in the
      request's `tools` or defined earlier in `messages`. It is no longer
      offered to the model from this point in the conversation onward.

      - `type: "tool_removal"`

      - `tool: BetaToolChangeToolReference or BetaToolChangeMCPToolReference or BetaToolChangeMCPToolsetReference`

        - `BetaToolChangeToolReference object`

          Reference to a single tool, by the name the model uses to call it: a
          tool declared in `tools` or defined by an earlier `tool_addition`
          block. Does not accept the composed `{server}_{name}` form the server
          assigns to MCP-resolved tools; use `mcp_tool_reference` or
          `mcp_toolset_reference` for those.

        - `BetaToolChangeMCPToolReference object`

          Reference to a single MCP tool by its server and remote name; the
          same `server_name`/`name` pair `mcp_tool_use` carries.

        - `BetaToolChangeMCPToolsetReference object`

          Reference to every tool in the named MCP server's toolset.

      - `cache_control: optional BetaCacheControlEphemeral or null`

        Create a cache control breakpoint at this content block.

### Beta Compaction Config

- `BetaCompactionConfig object`

  Compact the whole conversation and return a signed `compaction` block,
  alone, that a later request sends back first in `messages`, in place of
  the messages it summarizes. There is no trigger and no pause flag: sending
  the parameter compacts, and nothing is sampled after the block.

  The summarization prompt is the server's own unless `instructions` are
  given, which then replace it for this request; a value that is empty or
  only whitespace counts as absent.

  - `type: "summarize"`

  - `instructions: optional string or null`

    Replaces the server's default summarization prompt for this request. An empty or whitespace-only value counts as absent.

    maxLength: 16384

### Beta Compaction Content Block Delta

- `BetaCompactionContentBlockDelta object`

  - `type: "compaction_delta"`

    default: compaction_delta

  - `content: string or null`

  - `encrypted_content: string or null`

    Opaque metadata from prior compaction, to be round-tripped verbatim

### Beta Compaction Iteration Usage

- `BetaCompactionIterationUsage object`

  Token usage for a compaction iteration.

  - `type: "compaction"`

    Usage for a compaction iteration

    default: compaction

  - `cache_creation: BetaCacheCreation or null`

    Breakdown of cached tokens by TTL

    - `ephemeral_1h_input_tokens: number`

      The number of input tokens used to create the 1 hour cache entry.

      default: 0, minimum: 0

    - `ephemeral_5m_input_tokens: number`

      The number of input tokens used to create the 5 minute cache entry.

      default: 0, minimum: 0

  - `cache_creation_input_tokens: number`

    The number of input tokens used to create the cache entry.

    default: 0, minimum: 0

  - `cache_read_input_tokens: number`

    The number of input tokens read from the cache.

    default: 0, minimum: 0

  - `input_tokens: number`

    The number of input tokens which were used.

    minimum: 0

  - `output_tokens: number`

    The number of output tokens which were used.

    minimum: 0

### Beta Compaction Stop Details

- `BetaCompactionStopDetails object`

  The server compacted the conversation.

  - `type: "compaction"`

    default: compaction

### Beta Computer Cursor Position Config

- `BetaComputerCursorPositionConfig object`

  `cursor_position`'s config overrides.

  - `defer_loading: optional boolean or null`

    Defer loading for this member. Must resolve to the same value on every enabled member of the toolset.

  - `enabled: optional boolean or null`

    Whether this member is offered to the model. Default is per member, per the toolset's documentation. A member whose enabled resolves false is withheld from the served schema.

### Beta Computer Cursor Position Input

- `BetaComputerCursorPositionInput object`

  Get the current (x, y) pixel coordinate of the cursor.

### Beta Computer Cursor Position Tool Use Block

- `BetaComputerCursorPositionToolUseBlock object`

  - `type: "tool_use"`

    default: tool_use

  - `id: string`

    pattern: ^[a-zA-Z0-9_-]+$

  - `input: BetaComputerCursorPositionInput`

    Get the current (x, y) pixel coordinate of the cursor.

  - `name: "cursor_position"`

  - `toolset_name: "computer"`

  - `caller: optional BetaToolUseCaller`

    Which party invoked the tool call: the model directly, or a server tool on its behalf.

    - `BetaDirectCaller object`

      Tool invocation directly from the model.

      - `type: "direct"`

    - `BetaServerToolCaller object`

      Tool invocation generated by a server-side tool.

      - `type: "code_execution_20250825"`

      - `tool_id: string`

        pattern: ^srvtoolu_[a-zA-Z0-9_]+$

    - `BetaServerToolCaller20260120 object`

      - `type: "code_execution_20260120"`

      - `tool_id: string`

        pattern: ^srvtoolu_[a-zA-Z0-9_]+$

### Beta Computer Double Click Config

- `BetaComputerDoubleClickConfig object`

  `double_click`'s config overrides.

  - `defer_loading: optional boolean or null`

    Defer loading for this member. Must resolve to the same value on every enabled member of the toolset.

  - `enabled: optional boolean or null`

    Whether this member is offered to the model. Default is per member, per the toolset's documentation. A member whose enabled resolves false is withheld from the served schema.

### Beta Computer Double Click Input

- `BetaComputerDoubleClickInput object`

  Double-click the left mouse button at the specified (x, y) pixel coordinate, or
  the current cursor position if `coordinate` is omitted.

  - `coordinate: optional array of number or null`

    (x, y): x pixels from the left edge, y pixels from the top edge.

    minItems: 2, maxItems: 2

  - `text: optional string or null`

    Optional key combination to hold down during this action (e.g. "ctrl", "shift", "ctrl+shift").

### Beta Computer Double Click Tool Use Block

- `BetaComputerDoubleClickToolUseBlock object`

  - `type: "tool_use"`

    default: tool_use

  - `id: string`

    pattern: ^[a-zA-Z0-9_-]+$

  - `input: BetaComputerDoubleClickInput`

    Double-click the left mouse button at the specified (x, y) pixel coordinate, or
    the current cursor position if `coordinate` is omitted.

    - `coordinate: optional array of number or null`

      (x, y): x pixels from the left edge, y pixels from the top edge.

      minItems: 2, maxItems: 2

    - `text: optional string or null`

      Optional key combination to hold down during this action (e.g. "ctrl", "shift", "ctrl+shift").

  - `name: "double_click"`

  - `toolset_name: "computer"`

  - `caller: optional BetaToolUseCaller`

    Which party invoked the tool call: the model directly, or a server tool on its behalf.

    - `BetaDirectCaller object`

      Tool invocation directly from the model.

      - `type: "direct"`

    - `BetaServerToolCaller object`

      Tool invocation generated by a server-side tool.

      - `type: "code_execution_20250825"`

      - `tool_id: string`

        pattern: ^srvtoolu_[a-zA-Z0-9_]+$

    - `BetaServerToolCaller20260120 object`

      - `type: "code_execution_20260120"`

      - `tool_id: string`

        pattern: ^srvtoolu_[a-zA-Z0-9_]+$

### Beta Computer Hold Key Config

- `BetaComputerHoldKeyConfig object`

  `hold_key`'s config overrides.

  - `defer_loading: optional boolean or null`

    Defer loading for this member. Must resolve to the same value on every enabled member of the toolset.

  - `enabled: optional boolean or null`

    Whether this member is offered to the model. Default is per member, per the toolset's documentation. A member whose enabled resolves false is withheld from the served schema.

### Beta Computer Hold Key Input

- `BetaComputerHoldKeyInput object`

  Hold down a key or key-combination for a specified duration. Uses the same key
  syntax as `key`.

  - `duration: number`

    Duration to hold the key, in seconds.

    maximum: 300

  - `text: string`

    The key or key-combination to hold.

### Beta Computer Hold Key Tool Use Block

- `BetaComputerHoldKeyToolUseBlock object`

  - `type: "tool_use"`

    default: tool_use

  - `id: string`

    pattern: ^[a-zA-Z0-9_-]+$

  - `input: BetaComputerHoldKeyInput`

    Hold down a key or key-combination for a specified duration. Uses the same key
    syntax as `key`.

    - `duration: number`

      Duration to hold the key, in seconds.

      maximum: 300

    - `text: string`

      The key or key-combination to hold.

  - `name: "hold_key"`

  - `toolset_name: "computer"`

  - `caller: optional BetaToolUseCaller`

    Which party invoked the tool call: the model directly, or a server tool on its behalf.

    - `BetaDirectCaller object`

      Tool invocation directly from the model.

      - `type: "direct"`

    - `BetaServerToolCaller object`

      Tool invocation generated by a server-side tool.

      - `type: "code_execution_20250825"`

      - `tool_id: string`

        pattern: ^srvtoolu_[a-zA-Z0-9_]+$

    - `BetaServerToolCaller20260120 object`

      - `type: "code_execution_20260120"`

      - `tool_id: string`

        pattern: ^srvtoolu_[a-zA-Z0-9_]+$

### Beta Computer Key Config

- `BetaComputerKeyConfig object`

  `key`'s config overrides.

  - `defer_loading: optional boolean or null`

    Defer loading for this member. Must resolve to the same value on every enabled member of the toolset.

  - `enabled: optional boolean or null`

    Whether this member is offered to the model. Default is per member, per the toolset's documentation. A member whose enabled resolves false is withheld from the served schema.

### Beta Computer Key Input

- `BetaComputerKeyInput object`

  Press a key or key-combination on the keyboard. Use "+" to combine modifiers with
  a key (e.g. "ctrl+s", "alt+Tab", "ctrl+shift+Escape"). Key names are
  case-insensitive; common names like "Return", "Tab", "Escape", "Up", "Down",
  "Left", "Right", "Home", "End", "Page_Up", "Page_Down", "Delete", "BackSpace" are
  supported.

  - `text: string`

    The key or key-combination to press.

  - `repeat: optional number or null`

    Number of times to repeat the key press. Default is 1.

    minimum: 1, maximum: 100

### Beta Computer Key Tool Use Block

- `BetaComputerKeyToolUseBlock object`

  - `type: "tool_use"`

    default: tool_use

  - `id: string`

    pattern: ^[a-zA-Z0-9_-]+$

  - `input: BetaComputerKeyInput`

    Press a key or key-combination on the keyboard. Use "+" to combine modifiers with
    a key (e.g. "ctrl+s", "alt+Tab", "ctrl+shift+Escape"). Key names are
    case-insensitive; common names like "Return", "Tab", "Escape", "Up", "Down",
    "Left", "Right", "Home", "End", "Page_Up", "Page_Down", "Delete", "BackSpace" are
    supported.

    - `text: string`

      The key or key-combination to press.

    - `repeat: optional number or null`

      Number of times to repeat the key press. Default is 1.

      minimum: 1, maximum: 100

  - `name: "key"`

  - `toolset_name: "computer"`

  - `caller: optional BetaToolUseCaller`

    Which party invoked the tool call: the model directly, or a server tool on its behalf.

    - `BetaDirectCaller object`

      Tool invocation directly from the model.

      - `type: "direct"`

    - `BetaServerToolCaller object`

      Tool invocation generated by a server-side tool.

      - `type: "code_execution_20250825"`

      - `tool_id: string`

        pattern: ^srvtoolu_[a-zA-Z0-9_]+$

    - `BetaServerToolCaller20260120 object`

      - `type: "code_execution_20260120"`

      - `tool_id: string`

        pattern: ^srvtoolu_[a-zA-Z0-9_]+$

### Beta Computer Left Click Config

- `BetaComputerLeftClickConfig object`

  `left_click`'s config overrides.

  - `defer_loading: optional boolean or null`

    Defer loading for this member. Must resolve to the same value on every enabled member of the toolset.

  - `enabled: optional boolean or null`

    Whether this member is offered to the model. Default is per member, per the toolset's documentation. A member whose enabled resolves false is withheld from the served schema.

### Beta Computer Left Click Drag Config

- `BetaComputerLeftClickDragConfig object`

  `left_click_drag`'s config overrides.

  - `defer_loading: optional boolean or null`

    Defer loading for this member. Must resolve to the same value on every enabled member of the toolset.

  - `enabled: optional boolean or null`

    Whether this member is offered to the model. Default is per member, per the toolset's documentation. A member whose enabled resolves false is withheld from the served schema.

### Beta Computer Left Click Drag Input

- `BetaComputerLeftClickDragInput object`

  Click and drag the cursor from `start_coordinate` to `coordinate`.

  - `coordinate: array of number`

    (x, y): x pixels from the left edge, y pixels from the top edge.

    minItems: 2, maxItems: 2

  - `start_coordinate: array of number`

    (x, y): x pixels from the left edge, y pixels from the top edge.

    minItems: 2, maxItems: 2

  - `text: optional string or null`

    Optional key combination to hold down during this action (e.g. "ctrl", "shift", "ctrl+shift").

### Beta Computer Left Click Drag Tool Use Block

- `BetaComputerLeftClickDragToolUseBlock object`

  - `type: "tool_use"`

    default: tool_use

  - `id: string`

    pattern: ^[a-zA-Z0-9_-]+$

  - `input: BetaComputerLeftClickDragInput`

    Click and drag the cursor from `start_coordinate` to `coordinate`.

    - `coordinate: array of number`

      (x, y): x pixels from the left edge, y pixels from the top edge.

      minItems: 2, maxItems: 2

    - `start_coordinate: array of number`

      (x, y): x pixels from the left edge, y pixels from the top edge.

      minItems: 2, maxItems: 2

    - `text: optional string or null`

      Optional key combination to hold down during this action (e.g. "ctrl", "shift", "ctrl+shift").

  - `name: "left_click_drag"`

  - `toolset_name: "computer"`

  - `caller: optional BetaToolUseCaller`

    Which party invoked the tool call: the model directly, or a server tool on its behalf.

    - `BetaDirectCaller object`

      Tool invocation directly from the model.

      - `type: "direct"`

    - `BetaServerToolCaller object`

      Tool invocation generated by a server-side tool.

      - `type: "code_execution_20250825"`

      - `tool_id: string`

        pattern: ^srvtoolu_[a-zA-Z0-9_]+$

    - `BetaServerToolCaller20260120 object`

      - `type: "code_execution_20260120"`

      - `tool_id: string`

        pattern: ^srvtoolu_[a-zA-Z0-9_]+$

### Beta Computer Left Click Input

- `BetaComputerLeftClickInput object`

  Click the left mouse button at the specified (x, y) pixel coordinate, or the
  current cursor position if `coordinate` is omitted.

  - `coordinate: optional array of number or null`

    (x, y): x pixels from the left edge, y pixels from the top edge.

    minItems: 2, maxItems: 2

  - `text: optional string or null`

    Optional key combination to hold down during this action (e.g. "ctrl", "shift", "ctrl+shift").

### Beta Computer Left Click Tool Use Block

- `BetaComputerLeftClickToolUseBlock object`

  - `type: "tool_use"`

    default: tool_use

  - `id: string`

    pattern: ^[a-zA-Z0-9_-]+$

  - `input: BetaComputerLeftClickInput`

    Click the left mouse button at the specified (x, y) pixel coordinate, or the
    current cursor position if `coordinate` is omitted.

    - `coordinate: optional array of number or null`

      (x, y): x pixels from the left edge, y pixels from the top edge.

      minItems: 2, maxItems: 2

    - `text: optional string or null`

      Optional key combination to hold down during this action (e.g. "ctrl", "shift", "ctrl+shift").

  - `name: "left_click"`

  - `toolset_name: "computer"`

  - `caller: optional BetaToolUseCaller`

    Which party invoked the tool call: the model directly, or a server tool on its behalf.

    - `BetaDirectCaller object`

      Tool invocation directly from the model.

      - `type: "direct"`

    - `BetaServerToolCaller object`

      Tool invocation generated by a server-side tool.

      - `type: "code_execution_20250825"`

      - `tool_id: string`

        pattern: ^srvtoolu_[a-zA-Z0-9_]+$

    - `BetaServerToolCaller20260120 object`

      - `type: "code_execution_20260120"`

      - `tool_id: string`

        pattern: ^srvtoolu_[a-zA-Z0-9_]+$

### Beta Computer Left Mouse Down Config

- `BetaComputerLeftMouseDownConfig object`

  `left_mouse_down`'s config overrides.

  - `defer_loading: optional boolean or null`

    Defer loading for this member. Must resolve to the same value on every enabled member of the toolset.

  - `enabled: optional boolean or null`

    Whether this member is offered to the model. Default is per member, per the toolset's documentation. A member whose enabled resolves false is withheld from the served schema.

### Beta Computer Left Mouse Down Input

- `BetaComputerLeftMouseDownInput object`

  Press and hold the left mouse button at the current cursor position.

### Beta Computer Left Mouse Down Tool Use Block

- `BetaComputerLeftMouseDownToolUseBlock object`

  - `type: "tool_use"`

    default: tool_use

  - `id: string`

    pattern: ^[a-zA-Z0-9_-]+$

  - `input: BetaComputerLeftMouseDownInput`

    Press and hold the left mouse button at the current cursor position.

  - `name: "left_mouse_down"`

  - `toolset_name: "computer"`

  - `caller: optional BetaToolUseCaller`

    Which party invoked the tool call: the model directly, or a server tool on its behalf.

    - `BetaDirectCaller object`

      Tool invocation directly from the model.

      - `type: "direct"`

    - `BetaServerToolCaller object`

      Tool invocation generated by a server-side tool.

      - `type: "code_execution_20250825"`

      - `tool_id: string`

        pattern: ^srvtoolu_[a-zA-Z0-9_]+$

    - `BetaServerToolCaller20260120 object`

      - `type: "code_execution_20260120"`

      - `tool_id: string`

        pattern: ^srvtoolu_[a-zA-Z0-9_]+$

### Beta Computer Left Mouse Up Config

- `BetaComputerLeftMouseUpConfig object`

  `left_mouse_up`'s config overrides.

  - `defer_loading: optional boolean or null`

    Defer loading for this member. Must resolve to the same value on every enabled member of the toolset.

  - `enabled: optional boolean or null`

    Whether this member is offered to the model. Default is per member, per the toolset's documentation. A member whose enabled resolves false is withheld from the served schema.

### Beta Computer Left Mouse Up Input

- `BetaComputerLeftMouseUpInput object`

  Release the left mouse button.

### Beta Computer Left Mouse Up Tool Use Block

- `BetaComputerLeftMouseUpToolUseBlock object`

  - `type: "tool_use"`

    default: tool_use

  - `id: string`

    pattern: ^[a-zA-Z0-9_-]+$

  - `input: BetaComputerLeftMouseUpInput`

    Release the left mouse button.

  - `name: "left_mouse_up"`

  - `toolset_name: "computer"`

  - `caller: optional BetaToolUseCaller`

    Which party invoked the tool call: the model directly, or a server tool on its behalf.

    - `BetaDirectCaller object`

      Tool invocation directly from the model.

      - `type: "direct"`

    - `BetaServerToolCaller object`

      Tool invocation generated by a server-side tool.

      - `type: "code_execution_20250825"`

      - `tool_id: string`

        pattern: ^srvtoolu_[a-zA-Z0-9_]+$

    - `BetaServerToolCaller20260120 object`

      - `type: "code_execution_20260120"`

      - `tool_id: string`

        pattern: ^srvtoolu_[a-zA-Z0-9_]+$

### Beta Computer Middle Click Config

- `BetaComputerMiddleClickConfig object`

  `middle_click`'s config overrides.

  - `defer_loading: optional boolean or null`

    Defer loading for this member. Must resolve to the same value on every enabled member of the toolset.

  - `enabled: optional boolean or null`

    Whether this member is offered to the model. Default is per member, per the toolset's documentation. A member whose enabled resolves false is withheld from the served schema.

### Beta Computer Middle Click Input

- `BetaComputerMiddleClickInput object`

  Click the middle mouse button at the specified (x, y) pixel coordinate, or the
  current cursor position if `coordinate` is omitted.

  - `coordinate: optional array of number or null`

    (x, y): x pixels from the left edge, y pixels from the top edge.

    minItems: 2, maxItems: 2

  - `text: optional string or null`

    Optional key combination to hold down during this action (e.g. "ctrl", "shift", "ctrl+shift").

### Beta Computer Middle Click Tool Use Block

- `BetaComputerMiddleClickToolUseBlock object`

  - `type: "tool_use"`

    default: tool_use

  - `id: string`

    pattern: ^[a-zA-Z0-9_-]+$

  - `input: BetaComputerMiddleClickInput`

    Click the middle mouse button at the specified (x, y) pixel coordinate, or the
    current cursor position if `coordinate` is omitted.

    - `coordinate: optional array of number or null`

      (x, y): x pixels from the left edge, y pixels from the top edge.

      minItems: 2, maxItems: 2

    - `text: optional string or null`

      Optional key combination to hold down during this action (e.g. "ctrl", "shift", "ctrl+shift").

  - `name: "middle_click"`

  - `toolset_name: "computer"`

  - `caller: optional BetaToolUseCaller`

    Which party invoked the tool call: the model directly, or a server tool on its behalf.

    - `BetaDirectCaller object`

      Tool invocation directly from the model.

      - `type: "direct"`

    - `BetaServerToolCaller object`

      Tool invocation generated by a server-side tool.

      - `type: "code_execution_20250825"`

      - `tool_id: string`

        pattern: ^srvtoolu_[a-zA-Z0-9_]+$

    - `BetaServerToolCaller20260120 object`

      - `type: "code_execution_20260120"`

      - `tool_id: string`

        pattern: ^srvtoolu_[a-zA-Z0-9_]+$

### Beta Computer Mouse Move Config

- `BetaComputerMouseMoveConfig object`

  `mouse_move`'s config overrides.

  - `defer_loading: optional boolean or null`

    Defer loading for this member. Must resolve to the same value on every enabled member of the toolset.

  - `enabled: optional boolean or null`

    Whether this member is offered to the model. Default is per member, per the toolset's documentation. A member whose enabled resolves false is withheld from the served schema.

### Beta Computer Mouse Move Input

- `BetaComputerMouseMoveInput object`

  Move the cursor to a specified (x, y) pixel coordinate. Use this ONLY to hover
  without clicking; otherwise use a click action directly.

  - `coordinate: array of number`

    (x, y): x pixels from the left edge, y pixels from the top edge.

    minItems: 2, maxItems: 2

### Beta Computer Mouse Move Tool Use Block

- `BetaComputerMouseMoveToolUseBlock object`

  - `type: "tool_use"`

    default: tool_use

  - `id: string`

    pattern: ^[a-zA-Z0-9_-]+$

  - `input: BetaComputerMouseMoveInput`

    Move the cursor to a specified (x, y) pixel coordinate. Use this ONLY to hover
    without clicking; otherwise use a click action directly.

    - `coordinate: array of number`

      (x, y): x pixels from the left edge, y pixels from the top edge.

      minItems: 2, maxItems: 2

  - `name: "mouse_move"`

  - `toolset_name: "computer"`

  - `caller: optional BetaToolUseCaller`

    Which party invoked the tool call: the model directly, or a server tool on its behalf.

    - `BetaDirectCaller object`

      Tool invocation directly from the model.

      - `type: "direct"`

    - `BetaServerToolCaller object`

      Tool invocation generated by a server-side tool.

      - `type: "code_execution_20250825"`

      - `tool_id: string`

        pattern: ^srvtoolu_[a-zA-Z0-9_]+$

    - `BetaServerToolCaller20260120 object`

      - `type: "code_execution_20260120"`

      - `tool_id: string`

        pattern: ^srvtoolu_[a-zA-Z0-9_]+$

### Beta Computer Right Click Config

- `BetaComputerRightClickConfig object`

  `right_click`'s config overrides.

  - `defer_loading: optional boolean or null`

    Defer loading for this member. Must resolve to the same value on every enabled member of the toolset.

  - `enabled: optional boolean or null`

    Whether this member is offered to the model. Default is per member, per the toolset's documentation. A member whose enabled resolves false is withheld from the served schema.

### Beta Computer Right Click Input

- `BetaComputerRightClickInput object`

  Click the right mouse button at the specified (x, y) pixel coordinate, or the
  current cursor position if `coordinate` is omitted.

  - `coordinate: optional array of number or null`

    (x, y): x pixels from the left edge, y pixels from the top edge.

    minItems: 2, maxItems: 2

  - `text: optional string or null`

    Optional key combination to hold down during this action (e.g. "ctrl", "shift", "ctrl+shift").

### Beta Computer Right Click Tool Use Block

- `BetaComputerRightClickToolUseBlock object`

  - `type: "tool_use"`

    default: tool_use

  - `id: string`

    pattern: ^[a-zA-Z0-9_-]+$

  - `input: BetaComputerRightClickInput`

    Click the right mouse button at the specified (x, y) pixel coordinate, or the
    current cursor position if `coordinate` is omitted.

    - `coordinate: optional array of number or null`

      (x, y): x pixels from the left edge, y pixels from the top edge.

      minItems: 2, maxItems: 2

    - `text: optional string or null`

      Optional key combination to hold down during this action (e.g. "ctrl", "shift", "ctrl+shift").

  - `name: "right_click"`

  - `toolset_name: "computer"`

  - `caller: optional BetaToolUseCaller`

    Which party invoked the tool call: the model directly, or a server tool on its behalf.

    - `BetaDirectCaller object`

      Tool invocation directly from the model.

      - `type: "direct"`

    - `BetaServerToolCaller object`

      Tool invocation generated by a server-side tool.

      - `type: "code_execution_20250825"`

      - `tool_id: string`

        pattern: ^srvtoolu_[a-zA-Z0-9_]+$

    - `BetaServerToolCaller20260120 object`

      - `type: "code_execution_20260120"`

      - `tool_id: string`

        pattern: ^srvtoolu_[a-zA-Z0-9_]+$

### Beta Computer Screenshot Config

- `BetaComputerScreenshotConfig object`

  `screenshot`'s config overrides.

  - `defer_loading: optional boolean or null`

    Defer loading for this member. Must resolve to the same value on every enabled member of the toolset.

  - `enabled: optional boolean or null`

    Whether this member is offered to the model. Default is per member, per the toolset's documentation. A member whose enabled resolves false is withheld from the served schema.

### Beta Computer Screenshot Input

- `BetaComputerScreenshotInput object`

  Take a screenshot of the screen.

### Beta Computer Screenshot Tool Use Block

- `BetaComputerScreenshotToolUseBlock object`

  - `type: "tool_use"`

    default: tool_use

  - `id: string`

    pattern: ^[a-zA-Z0-9_-]+$

  - `input: BetaComputerScreenshotInput`

    Take a screenshot of the screen.

  - `name: "screenshot"`

  - `toolset_name: "computer"`

  - `caller: optional BetaToolUseCaller`

    Which party invoked the tool call: the model directly, or a server tool on its behalf.

    - `BetaDirectCaller object`

      Tool invocation directly from the model.

      - `type: "direct"`

    - `BetaServerToolCaller object`

      Tool invocation generated by a server-side tool.

      - `type: "code_execution_20250825"`

      - `tool_id: string`

        pattern: ^srvtoolu_[a-zA-Z0-9_]+$

    - `BetaServerToolCaller20260120 object`

      - `type: "code_execution_20260120"`

      - `tool_id: string`

        pattern: ^srvtoolu_[a-zA-Z0-9_]+$

### Beta Computer Scroll Config

- `BetaComputerScrollConfig object`

  `scroll`'s config overrides.

  - `defer_loading: optional boolean or null`

    Defer loading for this member. Must resolve to the same value on every enabled member of the toolset.

  - `enabled: optional boolean or null`

    Whether this member is offered to the model. Default is per member, per the toolset's documentation. A member whose enabled resolves false is withheld from the served schema.

### Beta Computer Scroll Direction

- `BetaComputerScrollDirection = "up" or "down" or "left" or "right"`

  - `"up"`

  - `"down"`

  - `"left"`

  - `"right"`

### Beta Computer Scroll Input

- `BetaComputerScrollInput object`

  Scroll the screen at the specified (x, y) pixel coordinate, or the current cursor
  position if `coordinate` is omitted. Do NOT use PageUp/PageDown to scroll.

  - `scroll_amount: number`

    Number of 'clicks' of the scroll wheel.

  - `scroll_direction: BetaComputerScrollDirection`

    - `"up"`

    - `"down"`

    - `"left"`

    - `"right"`

  - `coordinate: optional array of number or null`

    (x, y): x pixels from the left edge, y pixels from the top edge.

    minItems: 2, maxItems: 2

  - `text: optional string or null`

    Optional key combination to hold down during this action (e.g. "ctrl", "shift", "ctrl+shift").

### Beta Computer Scroll Tool Use Block

- `BetaComputerScrollToolUseBlock object`

  - `type: "tool_use"`

    default: tool_use

  - `id: string`

    pattern: ^[a-zA-Z0-9_-]+$

  - `input: BetaComputerScrollInput`

    Scroll the screen at the specified (x, y) pixel coordinate, or the current cursor
    position if `coordinate` is omitted. Do NOT use PageUp/PageDown to scroll.

    - `scroll_amount: number`

      Number of 'clicks' of the scroll wheel.

    - `scroll_direction: BetaComputerScrollDirection`

      - `"up"`

      - `"down"`

      - `"left"`

      - `"right"`

    - `coordinate: optional array of number or null`

      (x, y): x pixels from the left edge, y pixels from the top edge.

      minItems: 2, maxItems: 2

    - `text: optional string or null`

      Optional key combination to hold down during this action (e.g. "ctrl", "shift", "ctrl+shift").

  - `name: "scroll"`

  - `toolset_name: "computer"`

  - `caller: optional BetaToolUseCaller`

    Which party invoked the tool call: the model directly, or a server tool on its behalf.

    - `BetaDirectCaller object`

      Tool invocation directly from the model.

      - `type: "direct"`

    - `BetaServerToolCaller object`

      Tool invocation generated by a server-side tool.

      - `type: "code_execution_20250825"`

      - `tool_id: string`

        pattern: ^srvtoolu_[a-zA-Z0-9_]+$

    - `BetaServerToolCaller20260120 object`

      - `type: "code_execution_20260120"`

      - `tool_id: string`

        pattern: ^srvtoolu_[a-zA-Z0-9_]+$

### Beta Computer Tool Use Block

- `BetaComputerToolUseBlock = BetaComputerKeyToolUseBlock or BetaComputerHoldKeyToolUseBlock or BetaComputerTypeToolUseBlock or 14 more`

  - `BetaComputerKeyToolUseBlock object`

    - `type: "tool_use"`

      default: tool_use

    - `id: string`

      pattern: ^[a-zA-Z0-9_-]+$

    - `input: BetaComputerKeyInput`

      Press a key or key-combination on the keyboard. Use "+" to combine modifiers with
      a key (e.g. "ctrl+s", "alt+Tab", "ctrl+shift+Escape"). Key names are
      case-insensitive; common names like "Return", "Tab", "Escape", "Up", "Down",
      "Left", "Right", "Home", "End", "Page_Up", "Page_Down", "Delete", "BackSpace" are
      supported.

      - `text: string`

        The key or key-combination to press.

      - `repeat: optional number or null`

        Number of times to repeat the key press. Default is 1.

        minimum: 1, maximum: 100

    - `name: "key"`

    - `toolset_name: "computer"`

    - `caller: optional BetaToolUseCaller`

      Which party invoked the tool call: the model directly, or a server tool on its behalf.

      - `BetaDirectCaller object`

        Tool invocation directly from the model.

        - `type: "direct"`

      - `BetaServerToolCaller object`

        Tool invocation generated by a server-side tool.

        - `type: "code_execution_20250825"`

        - `tool_id: string`

          pattern: ^srvtoolu_[a-zA-Z0-9_]+$

      - `BetaServerToolCaller20260120 object`

        - `type: "code_execution_20260120"`

        - `tool_id: string`

          pattern: ^srvtoolu_[a-zA-Z0-9_]+$

  - `BetaComputerHoldKeyToolUseBlock object`

    - `type: "tool_use"`

      default: tool_use

    - `id: string`

      pattern: ^[a-zA-Z0-9_-]+$

    - `input: BetaComputerHoldKeyInput`

      Hold down a key or key-combination for a specified duration. Uses the same key
      syntax as `key`.

      - `duration: number`

        Duration to hold the key, in seconds.

        maximum: 300

      - `text: string`

        The key or key-combination to hold.

    - `name: "hold_key"`

    - `toolset_name: "computer"`

    - `caller: optional BetaToolUseCaller`

      Which party invoked the tool call: the model directly, or a server tool on its behalf.

  - `BetaComputerTypeToolUseBlock object`

    - `type: "tool_use"`

      default: tool_use

    - `id: string`

      pattern: ^[a-zA-Z0-9_-]+$

    - `input: BetaComputerTypeInput`

      Type a string of text on the keyboard.

      - `text: string`

        The text to type.

    - `name: "type"`

    - `toolset_name: "computer"`

    - `caller: optional BetaToolUseCaller`

      Which party invoked the tool call: the model directly, or a server tool on its behalf.

  - `BetaComputerCursorPositionToolUseBlock object`

    - `type: "tool_use"`

      default: tool_use

    - `id: string`

      pattern: ^[a-zA-Z0-9_-]+$

    - `input: BetaComputerCursorPositionInput`

      Get the current (x, y) pixel coordinate of the cursor.

    - `name: "cursor_position"`

    - `toolset_name: "computer"`

    - `caller: optional BetaToolUseCaller`

      Which party invoked the tool call: the model directly, or a server tool on its behalf.

  - `BetaComputerMouseMoveToolUseBlock object`

    - `type: "tool_use"`

      default: tool_use

    - `id: string`

      pattern: ^[a-zA-Z0-9_-]+$

    - `input: BetaComputerMouseMoveInput`

      Move the cursor to a specified (x, y) pixel coordinate. Use this ONLY to hover
      without clicking; otherwise use a click action directly.

      - `coordinate: array of number`

        (x, y): x pixels from the left edge, y pixels from the top edge.

        minItems: 2, maxItems: 2

    - `name: "mouse_move"`

    - `toolset_name: "computer"`

    - `caller: optional BetaToolUseCaller`

      Which party invoked the tool call: the model directly, or a server tool on its behalf.

  - `BetaComputerLeftMouseDownToolUseBlock object`

    - `type: "tool_use"`

      default: tool_use

    - `id: string`

      pattern: ^[a-zA-Z0-9_-]+$

    - `input: BetaComputerLeftMouseDownInput`

      Press and hold the left mouse button at the current cursor position.

    - `name: "left_mouse_down"`

    - `toolset_name: "computer"`

    - `caller: optional BetaToolUseCaller`

      Which party invoked the tool call: the model directly, or a server tool on its behalf.

  - `BetaComputerLeftMouseUpToolUseBlock object`

    - `type: "tool_use"`

      default: tool_use

    - `id: string`

      pattern: ^[a-zA-Z0-9_-]+$

    - `input: BetaComputerLeftMouseUpInput`

      Release the left mouse button.

    - `name: "left_mouse_up"`

    - `toolset_name: "computer"`

    - `caller: optional BetaToolUseCaller`

      Which party invoked the tool call: the model directly, or a server tool on its behalf.

  - `BetaComputerLeftClickToolUseBlock object`

    - `type: "tool_use"`

      default: tool_use

    - `id: string`

      pattern: ^[a-zA-Z0-9_-]+$

    - `input: BetaComputerLeftClickInput`

      Click the left mouse button at the specified (x, y) pixel coordinate, or the
      current cursor position if `coordinate` is omitted.

      - `coordinate: optional array of number or null`

        (x, y): x pixels from the left edge, y pixels from the top edge.

        minItems: 2, maxItems: 2

      - `text: optional string or null`

        Optional key combination to hold down during this action (e.g. "ctrl", "shift", "ctrl+shift").

    - `name: "left_click"`

    - `toolset_name: "computer"`

    - `caller: optional BetaToolUseCaller`

      Which party invoked the tool call: the model directly, or a server tool on its behalf.

  - `BetaComputerLeftClickDragToolUseBlock object`

    - `type: "tool_use"`

      default: tool_use

    - `id: string`

      pattern: ^[a-zA-Z0-9_-]+$

    - `input: BetaComputerLeftClickDragInput`

      Click and drag the cursor from `start_coordinate` to `coordinate`.

      - `coordinate: array of number`

        (x, y): x pixels from the left edge, y pixels from the top edge.

        minItems: 2, maxItems: 2

      - `start_coordinate: array of number`

        (x, y): x pixels from the left edge, y pixels from the top edge.

        minItems: 2, maxItems: 2

      - `text: optional string or null`

        Optional key combination to hold down during this action (e.g. "ctrl", "shift", "ctrl+shift").

    - `name: "left_click_drag"`

    - `toolset_name: "computer"`

    - `caller: optional BetaToolUseCaller`

      Which party invoked the tool call: the model directly, or a server tool on its behalf.

  - `BetaComputerRightClickToolUseBlock object`

    - `type: "tool_use"`

      default: tool_use

    - `id: string`

      pattern: ^[a-zA-Z0-9_-]+$

    - `input: BetaComputerRightClickInput`

      Click the right mouse button at the specified (x, y) pixel coordinate, or the
      current cursor position if `coordinate` is omitted.

      - `coordinate: optional array of number or null`

        (x, y): x pixels from the left edge, y pixels from the top edge.

        minItems: 2, maxItems: 2

      - `text: optional string or null`

        Optional key combination to hold down during this action (e.g. "ctrl", "shift", "ctrl+shift").

    - `name: "right_click"`

    - `toolset_name: "computer"`

    - `caller: optional BetaToolUseCaller`

      Which party invoked the tool call: the model directly, or a server tool on its behalf.

  - `BetaComputerMiddleClickToolUseBlock object`

    - `type: "tool_use"`

      default: tool_use

    - `id: string`

      pattern: ^[a-zA-Z0-9_-]+$

    - `input: BetaComputerMiddleClickInput`

      Click the middle mouse button at the specified (x, y) pixel coordinate, or the
      current cursor position if `coordinate` is omitted.

      - `coordinate: optional array of number or null`

        (x, y): x pixels from the left edge, y pixels from the top edge.

        minItems: 2, maxItems: 2

      - `text: optional string or null`

        Optional key combination to hold down during this action (e.g. "ctrl", "shift", "ctrl+shift").

    - `name: "middle_click"`

    - `toolset_name: "computer"`

    - `caller: optional BetaToolUseCaller`

      Which party invoked the tool call: the model directly, or a server tool on its behalf.

  - `BetaComputerDoubleClickToolUseBlock object`

    - `type: "tool_use"`

      default: tool_use

    - `id: string`

      pattern: ^[a-zA-Z0-9_-]+$

    - `input: BetaComputerDoubleClickInput`

      Double-click the left mouse button at the specified (x, y) pixel coordinate, or
      the current cursor position if `coordinate` is omitted.

      - `coordinate: optional array of number or null`

        (x, y): x pixels from the left edge, y pixels from the top edge.

        minItems: 2, maxItems: 2

      - `text: optional string or null`

        Optional key combination to hold down during this action (e.g. "ctrl", "shift", "ctrl+shift").

    - `name: "double_click"`

    - `toolset_name: "computer"`

    - `caller: optional BetaToolUseCaller`

      Which party invoked the tool call: the model directly, or a server tool on its behalf.

  - `BetaComputerTripleClickToolUseBlock object`

    - `type: "tool_use"`

      default: tool_use

    - `id: string`

      pattern: ^[a-zA-Z0-9_-]+$

    - `input: BetaComputerTripleClickInput`

      Triple-click the left mouse button at the specified (x, y) pixel coordinate, or
      the current cursor position if `coordinate` is omitted.

      - `coordinate: optional array of number or null`

        (x, y): x pixels from the left edge, y pixels from the top edge.

        minItems: 2, maxItems: 2

      - `text: optional string or null`

        Optional key combination to hold down during this action (e.g. "ctrl", "shift", "ctrl+shift").

    - `name: "triple_click"`

    - `toolset_name: "computer"`

    - `caller: optional BetaToolUseCaller`

      Which party invoked the tool call: the model directly, or a server tool on its behalf.

  - `BetaComputerScrollToolUseBlock object`

    - `type: "tool_use"`

      default: tool_use

    - `id: string`

      pattern: ^[a-zA-Z0-9_-]+$

    - `input: BetaComputerScrollInput`

      Scroll the screen at the specified (x, y) pixel coordinate, or the current cursor
      position if `coordinate` is omitted. Do NOT use PageUp/PageDown to scroll.

      - `scroll_amount: number`

        Number of 'clicks' of the scroll wheel.

      - `scroll_direction: BetaComputerScrollDirection`

        - `"up"`

        - `"down"`

        - `"left"`

        - `"right"`

      - `coordinate: optional array of number or null`

        (x, y): x pixels from the left edge, y pixels from the top edge.

        minItems: 2, maxItems: 2

      - `text: optional string or null`

        Optional key combination to hold down during this action (e.g. "ctrl", "shift", "ctrl+shift").

    - `name: "scroll"`

    - `toolset_name: "computer"`

    - `caller: optional BetaToolUseCaller`

      Which party invoked the tool call: the model directly, or a server tool on its behalf.

  - `BetaComputerWaitToolUseBlock object`

    - `type: "tool_use"`

      default: tool_use

    - `id: string`

      pattern: ^[a-zA-Z0-9_-]+$

    - `input: BetaComputerWaitInput`

      Wait for a specified duration.

      - `duration: number`

        Duration to wait, in seconds.

        maximum: 300

    - `name: "wait"`

    - `toolset_name: "computer"`

    - `caller: optional BetaToolUseCaller`

      Which party invoked the tool call: the model directly, or a server tool on its behalf.

  - `BetaComputerScreenshotToolUseBlock object`

    - `type: "tool_use"`

      default: tool_use

    - `id: string`

      pattern: ^[a-zA-Z0-9_-]+$

    - `input: BetaComputerScreenshotInput`

      Take a screenshot of the screen.

    - `name: "screenshot"`

    - `toolset_name: "computer"`

    - `caller: optional BetaToolUseCaller`

      Which party invoked the tool call: the model directly, or a server tool on its behalf.

  - `BetaComputerZoomToolUseBlock object`

    - `type: "tool_use"`

      default: tool_use

    - `id: string`

      pattern: ^[a-zA-Z0-9_-]+$

    - `input: BetaComputerZoomInput`

      Take a screenshot of a rectangular region. Region coordinates are in the
      full-screenshot space (not physical display pixels). The crop is scaled up to
      fill the image budget so fine details become legible.

      - `region: array of number`

        (x0, y0, x1, y1): The region to capture.

        minItems: 4, maxItems: 4

    - `name: "zoom"`

    - `toolset_name: "computer"`

    - `caller: optional BetaToolUseCaller`

      Which party invoked the tool call: the model directly, or a server tool on its behalf.

### Beta Computer Toolset 20260801

- `BetaComputerToolset20260801 object`

  The computer toolset: a single `tools[]` entry (carrying no
  `name`) that declares the computer tool family. The model is
  served the family's tool with any members disabled via `configs`
  removed from its schema. Every member is enabled by default, zoom
  included. The single-tool options `display_number` and
  `enable_zoom` are not fields of a toolset entry — it carries only
  `type`, `configs`, and `cache_control`; zoom is controlled
  via `configs.zoom.enabled`.

  - `type: "computer_toolset_20260801"`

  - `cache_control: optional BetaCacheControlEphemeral or null`

    Create a cache control breakpoint at this content block.

    - `type: "ephemeral"`

    - `ttl: optional "5m" or "1h"`

      The time-to-live for the cache control breakpoint.

      This may be one the following values:

      - `5m`: 5 minutes
      - `1h`: 1 hour

      Defaults to `5m`. See [prompt caching pricing](https://platform.claude.com/docs/en/build-with-claude/prompt-caching?sdk=http) for details.

      - `"5m"`

      - `"1h"`

  - `configs: optional BetaComputerToolsetConfigs or null`

    Sparse per-member overrides, keyed by member name. Absent, null, and {} are equivalent; a member's defaults apply wherever its key is absent.

    - `type: optional BetaComputerTypeConfig or null`

      `type`'s config overrides.

      - `defer_loading: optional boolean or null`

        Defer loading for this member. Must resolve to the same value on every enabled member of the toolset.

      - `enabled: optional boolean or null`

        Whether this member is offered to the model. Default is per member, per the toolset's documentation. A member whose enabled resolves false is withheld from the served schema.

    - `cursor_position: optional BetaComputerCursorPositionConfig or null`

      `cursor_position`'s config overrides.

      - `defer_loading: optional boolean or null`

        Defer loading for this member. Must resolve to the same value on every enabled member of the toolset.

      - `enabled: optional boolean or null`

        Whether this member is offered to the model. Default is per member, per the toolset's documentation. A member whose enabled resolves false is withheld from the served schema.

    - `double_click: optional BetaComputerDoubleClickConfig or null`

      `double_click`'s config overrides.

      - `defer_loading: optional boolean or null`

        Defer loading for this member. Must resolve to the same value on every enabled member of the toolset.

      - `enabled: optional boolean or null`

        Whether this member is offered to the model. Default is per member, per the toolset's documentation. A member whose enabled resolves false is withheld from the served schema.

    - `hold_key: optional BetaComputerHoldKeyConfig or null`

      `hold_key`'s config overrides.

      - `defer_loading: optional boolean or null`

        Defer loading for this member. Must resolve to the same value on every enabled member of the toolset.

      - `enabled: optional boolean or null`

        Whether this member is offered to the model. Default is per member, per the toolset's documentation. A member whose enabled resolves false is withheld from the served schema.

    - `key: optional BetaComputerKeyConfig or null`

      `key`'s config overrides.

      - `defer_loading: optional boolean or null`

        Defer loading for this member. Must resolve to the same value on every enabled member of the toolset.

      - `enabled: optional boolean or null`

        Whether this member is offered to the model. Default is per member, per the toolset's documentation. A member whose enabled resolves false is withheld from the served schema.

    - `left_click: optional BetaComputerLeftClickConfig or null`

      `left_click`'s config overrides.

      - `defer_loading: optional boolean or null`

        Defer loading for this member. Must resolve to the same value on every enabled member of the toolset.

      - `enabled: optional boolean or null`

        Whether this member is offered to the model. Default is per member, per the toolset's documentation. A member whose enabled resolves false is withheld from the served schema.

    - `left_click_drag: optional BetaComputerLeftClickDragConfig or null`

      `left_click_drag`'s config overrides.

      - `defer_loading: optional boolean or null`

        Defer loading for this member. Must resolve to the same value on every enabled member of the toolset.

      - `enabled: optional boolean or null`

        Whether this member is offered to the model. Default is per member, per the toolset's documentation. A member whose enabled resolves false is withheld from the served schema.

    - `left_mouse_down: optional BetaComputerLeftMouseDownConfig or null`

      `left_mouse_down`'s config overrides.

      - `defer_loading: optional boolean or null`

        Defer loading for this member. Must resolve to the same value on every enabled member of the toolset.

      - `enabled: optional boolean or null`

        Whether this member is offered to the model. Default is per member, per the toolset's documentation. A member whose enabled resolves false is withheld from the served schema.

    - `left_mouse_up: optional BetaComputerLeftMouseUpConfig or null`

      `left_mouse_up`'s config overrides.

      - `defer_loading: optional boolean or null`

        Defer loading for this member. Must resolve to the same value on every enabled member of the toolset.

      - `enabled: optional boolean or null`

        Whether this member is offered to the model. Default is per member, per the toolset's documentation. A member whose enabled resolves false is withheld from the served schema.

    - `middle_click: optional BetaComputerMiddleClickConfig or null`

      `middle_click`'s config overrides.

      - `defer_loading: optional boolean or null`

        Defer loading for this member. Must resolve to the same value on every enabled member of the toolset.

      - `enabled: optional boolean or null`

        Whether this member is offered to the model. Default is per member, per the toolset's documentation. A member whose enabled resolves false is withheld from the served schema.

    - `mouse_move: optional BetaComputerMouseMoveConfig or null`

      `mouse_move`'s config overrides.

      - `defer_loading: optional boolean or null`

        Defer loading for this member. Must resolve to the same value on every enabled member of the toolset.

      - `enabled: optional boolean or null`

        Whether this member is offered to the model. Default is per member, per the toolset's documentation. A member whose enabled resolves false is withheld from the served schema.

    - `right_click: optional BetaComputerRightClickConfig or null`

      `right_click`'s config overrides.

      - `defer_loading: optional boolean or null`

        Defer loading for this member. Must resolve to the same value on every enabled member of the toolset.

      - `enabled: optional boolean or null`

        Whether this member is offered to the model. Default is per member, per the toolset's documentation. A member whose enabled resolves false is withheld from the served schema.

    - `screenshot: optional BetaComputerScreenshotConfig or null`

      `screenshot`'s config overrides.

      - `defer_loading: optional boolean or null`

        Defer loading for this member. Must resolve to the same value on every enabled member of the toolset.

      - `enabled: optional boolean or null`

        Whether this member is offered to the model. Default is per member, per the toolset's documentation. A member whose enabled resolves false is withheld from the served schema.

    - `scroll: optional BetaComputerScrollConfig or null`

      `scroll`'s config overrides.

      - `defer_loading: optional boolean or null`

        Defer loading for this member. Must resolve to the same value on every enabled member of the toolset.

      - `enabled: optional boolean or null`

        Whether this member is offered to the model. Default is per member, per the toolset's documentation. A member whose enabled resolves false is withheld from the served schema.

    - `triple_click: optional BetaComputerTripleClickConfig or null`

      `triple_click`'s config overrides.

      - `defer_loading: optional boolean or null`

        Defer loading for this member. Must resolve to the same value on every enabled member of the toolset.

      - `enabled: optional boolean or null`

        Whether this member is offered to the model. Default is per member, per the toolset's documentation. A member whose enabled resolves false is withheld from the served schema.

    - `wait: optional BetaComputerWaitConfig or null`

      `wait`'s config overrides.

      - `defer_loading: optional boolean or null`

        Defer loading for this member. Must resolve to the same value on every enabled member of the toolset.

      - `enabled: optional boolean or null`

        Whether this member is offered to the model. Default is per member, per the toolset's documentation. A member whose enabled resolves false is withheld from the served schema.

    - `zoom: optional BetaComputerZoomConfig or null`

      `zoom`'s config overrides.

      - `defer_loading: optional boolean or null`

        Defer loading for this member. Must resolve to the same value on every enabled member of the toolset.

      - `enabled: optional boolean or null`

        Whether this member is offered to the model. Default is per member, per the toolset's documentation. A member whose enabled resolves false is withheld from the served schema.

### Beta Computer Toolset Configs

- `BetaComputerToolsetConfigs object`

  Per-member configuration for `computer_toolset_20260801`: one
  optional field per member tool, keyed by the member name — the same
  name the member's `tool_use` blocks carry. Every member is an
  accepted key, and a member's defaults apply wherever its key is
  absent. Unknown keys are rejected: the field set is this toolset
  version's complete member set.

  - `type: optional BetaComputerTypeConfig or null`

    `type`'s config overrides.

    - `defer_loading: optional boolean or null`

      Defer loading for this member. Must resolve to the same value on every enabled member of the toolset.

    - `enabled: optional boolean or null`

      Whether this member is offered to the model. Default is per member, per the toolset's documentation. A member whose enabled resolves false is withheld from the served schema.

  - `cursor_position: optional BetaComputerCursorPositionConfig or null`

    `cursor_position`'s config overrides.

    - `defer_loading: optional boolean or null`

      Defer loading for this member. Must resolve to the same value on every enabled member of the toolset.

    - `enabled: optional boolean or null`

      Whether this member is offered to the model. Default is per member, per the toolset's documentation. A member whose enabled resolves false is withheld from the served schema.

  - `double_click: optional BetaComputerDoubleClickConfig or null`

    `double_click`'s config overrides.

    - `defer_loading: optional boolean or null`

      Defer loading for this member. Must resolve to the same value on every enabled member of the toolset.

    - `enabled: optional boolean or null`

      Whether this member is offered to the model. Default is per member, per the toolset's documentation. A member whose enabled resolves false is withheld from the served schema.

  - `hold_key: optional BetaComputerHoldKeyConfig or null`

    `hold_key`'s config overrides.

    - `defer_loading: optional boolean or null`

      Defer loading for this member. Must resolve to the same value on every enabled member of the toolset.

    - `enabled: optional boolean or null`

      Whether this member is offered to the model. Default is per member, per the toolset's documentation. A member whose enabled resolves false is withheld from the served schema.

  - `key: optional BetaComputerKeyConfig or null`

    `key`'s config overrides.

    - `defer_loading: optional boolean or null`

      Defer loading for this member. Must resolve to the same value on every enabled member of the toolset.

    - `enabled: optional boolean or null`

      Whether this member is offered to the model. Default is per member, per the toolset's documentation. A member whose enabled resolves false is withheld from the served schema.

  - `left_click: optional BetaComputerLeftClickConfig or null`

    `left_click`'s config overrides.

    - `defer_loading: optional boolean or null`

      Defer loading for this member. Must resolve to the same value on every enabled member of the toolset.

    - `enabled: optional boolean or null`

      Whether this member is offered to the model. Default is per member, per the toolset's documentation. A member whose enabled resolves false is withheld from the served schema.

  - `left_click_drag: optional BetaComputerLeftClickDragConfig or null`

    `left_click_drag`'s config overrides.

    - `defer_loading: optional boolean or null`

      Defer loading for this member. Must resolve to the same value on every enabled member of the toolset.

    - `enabled: optional boolean or null`

      Whether this member is offered to the model. Default is per member, per the toolset's documentation. A member whose enabled resolves false is withheld from the served schema.

  - `left_mouse_down: optional BetaComputerLeftMouseDownConfig or null`

    `left_mouse_down`'s config overrides.

    - `defer_loading: optional boolean or null`

      Defer loading for this member. Must resolve to the same value on every enabled member of the toolset.

    - `enabled: optional boolean or null`

      Whether this member is offered to the model. Default is per member, per the toolset's documentation. A member whose enabled resolves false is withheld from the served schema.

  - `left_mouse_up: optional BetaComputerLeftMouseUpConfig or null`

    `left_mouse_up`'s config overrides.

    - `defer_loading: optional boolean or null`

      Defer loading for this member. Must resolve to the same value on every enabled member of the toolset.

    - `enabled: optional boolean or null`

      Whether this member is offered to the model. Default is per member, per the toolset's documentation. A member whose enabled resolves false is withheld from the served schema.

  - `middle_click: optional BetaComputerMiddleClickConfig or null`

    `middle_click`'s config overrides.

    - `defer_loading: optional boolean or null`

      Defer loading for this member. Must resolve to the same value on every enabled member of the toolset.

    - `enabled: optional boolean or null`

      Whether this member is offered to the model. Default is per member, per the toolset's documentation. A member whose enabled resolves false is withheld from the served schema.

  - `mouse_move: optional BetaComputerMouseMoveConfig or null`

    `mouse_move`'s config overrides.

    - `defer_loading: optional boolean or null`

      Defer loading for this member. Must resolve to the same value on every enabled member of the toolset.

    - `enabled: optional boolean or null`

      Whether this member is offered to the model. Default is per member, per the toolset's documentation. A member whose enabled resolves false is withheld from the served schema.

  - `right_click: optional BetaComputerRightClickConfig or null`

    `right_click`'s config overrides.

    - `defer_loading: optional boolean or null`

      Defer loading for this member. Must resolve to the same value on every enabled member of the toolset.

    - `enabled: optional boolean or null`

      Whether this member is offered to the model. Default is per member, per the toolset's documentation. A member whose enabled resolves false is withheld from the served schema.

  - `screenshot: optional BetaComputerScreenshotConfig or null`

    `screenshot`'s config overrides.

    - `defer_loading: optional boolean or null`

      Defer loading for this member. Must resolve to the same value on every enabled member of the toolset.

    - `enabled: optional boolean or null`

      Whether this member is offered to the model. Default is per member, per the toolset's documentation. A member whose enabled resolves false is withheld from the served schema.

  - `scroll: optional BetaComputerScrollConfig or null`

    `scroll`'s config overrides.

    - `defer_loading: optional boolean or null`

      Defer loading for this member. Must resolve to the same value on every enabled member of the toolset.

    - `enabled: optional boolean or null`

      Whether this member is offered to the model. Default is per member, per the toolset's documentation. A member whose enabled resolves false is withheld from the served schema.

  - `triple_click: optional BetaComputerTripleClickConfig or null`

    `triple_click`'s config overrides.

    - `defer_loading: optional boolean or null`

      Defer loading for this member. Must resolve to the same value on every enabled member of the toolset.

    - `enabled: optional boolean or null`

      Whether this member is offered to the model. Default is per member, per the toolset's documentation. A member whose enabled resolves false is withheld from the served schema.

  - `wait: optional BetaComputerWaitConfig or null`

    `wait`'s config overrides.

    - `defer_loading: optional boolean or null`

      Defer loading for this member. Must resolve to the same value on every enabled member of the toolset.

    - `enabled: optional boolean or null`

      Whether this member is offered to the model. Default is per member, per the toolset's documentation. A member whose enabled resolves false is withheld from the served schema.

  - `zoom: optional BetaComputerZoomConfig or null`

    `zoom`'s config overrides.

    - `defer_loading: optional boolean or null`

      Defer loading for this member. Must resolve to the same value on every enabled member of the toolset.

    - `enabled: optional boolean or null`

      Whether this member is offered to the model. Default is per member, per the toolset's documentation. A member whose enabled resolves false is withheld from the served schema.

### Beta Computer Triple Click Config

- `BetaComputerTripleClickConfig object`

  `triple_click`'s config overrides.

  - `defer_loading: optional boolean or null`

    Defer loading for this member. Must resolve to the same value on every enabled member of the toolset.

  - `enabled: optional boolean or null`

    Whether this member is offered to the model. Default is per member, per the toolset's documentation. A member whose enabled resolves false is withheld from the served schema.

### Beta Computer Triple Click Input

- `BetaComputerTripleClickInput object`

  Triple-click the left mouse button at the specified (x, y) pixel coordinate, or
  the current cursor position if `coordinate` is omitted.

  - `coordinate: optional array of number or null`

    (x, y): x pixels from the left edge, y pixels from the top edge.

    minItems: 2, maxItems: 2

  - `text: optional string or null`

    Optional key combination to hold down during this action (e.g. "ctrl", "shift", "ctrl+shift").

### Beta Computer Triple Click Tool Use Block

- `BetaComputerTripleClickToolUseBlock object`

  - `type: "tool_use"`

    default: tool_use

  - `id: string`

    pattern: ^[a-zA-Z0-9_-]+$

  - `input: BetaComputerTripleClickInput`

    Triple-click the left mouse button at the specified (x, y) pixel coordinate, or
    the current cursor position if `coordinate` is omitted.

    - `coordinate: optional array of number or null`

      (x, y): x pixels from the left edge, y pixels from the top edge.

      minItems: 2, maxItems: 2

    - `text: optional string or null`

      Optional key combination to hold down during this action (e.g. "ctrl", "shift", "ctrl+shift").

  - `name: "triple_click"`

  - `toolset_name: "computer"`

  - `caller: optional BetaToolUseCaller`

    Which party invoked the tool call: the model directly, or a server tool on its behalf.

    - `BetaDirectCaller object`

      Tool invocation directly from the model.

      - `type: "direct"`

    - `BetaServerToolCaller object`

      Tool invocation generated by a server-side tool.

      - `type: "code_execution_20250825"`

      - `tool_id: string`

        pattern: ^srvtoolu_[a-zA-Z0-9_]+$

    - `BetaServerToolCaller20260120 object`

      - `type: "code_execution_20260120"`

      - `tool_id: string`

        pattern: ^srvtoolu_[a-zA-Z0-9_]+$

### Beta Computer Type Config

- `BetaComputerTypeConfig object`

  `type`'s config overrides.

  - `defer_loading: optional boolean or null`

    Defer loading for this member. Must resolve to the same value on every enabled member of the toolset.

  - `enabled: optional boolean or null`

    Whether this member is offered to the model. Default is per member, per the toolset's documentation. A member whose enabled resolves false is withheld from the served schema.

### Beta Computer Type Input

- `BetaComputerTypeInput object`

  Type a string of text on the keyboard.

  - `text: string`

    The text to type.

### Beta Computer Type Tool Use Block

- `BetaComputerTypeToolUseBlock object`

  - `type: "tool_use"`

    default: tool_use

  - `id: string`

    pattern: ^[a-zA-Z0-9_-]+$

  - `input: BetaComputerTypeInput`

    Type a string of text on the keyboard.

    - `text: string`

      The text to type.

  - `name: "type"`

  - `toolset_name: "computer"`

  - `caller: optional BetaToolUseCaller`

    Which party invoked the tool call: the model directly, or a server tool on its behalf.

    - `BetaDirectCaller object`

      Tool invocation directly from the model.

      - `type: "direct"`

    - `BetaServerToolCaller object`

      Tool invocation generated by a server-side tool.

      - `type: "code_execution_20250825"`

      - `tool_id: string`

        pattern: ^srvtoolu_[a-zA-Z0-9_]+$

    - `BetaServerToolCaller20260120 object`

      - `type: "code_execution_20260120"`

      - `tool_id: string`

        pattern: ^srvtoolu_[a-zA-Z0-9_]+$

### Beta Computer Wait Config

- `BetaComputerWaitConfig object`

  `wait`'s config overrides.

  - `defer_loading: optional boolean or null`

    Defer loading for this member. Must resolve to the same value on every enabled member of the toolset.

  - `enabled: optional boolean or null`

    Whether this member is offered to the model. Default is per member, per the toolset's documentation. A member whose enabled resolves false is withheld from the served schema.

### Beta Computer Wait Input

- `BetaComputerWaitInput object`

  Wait for a specified duration.

  - `duration: number`

    Duration to wait, in seconds.

    maximum: 300

### Beta Computer Wait Tool Use Block

- `BetaComputerWaitToolUseBlock object`

  - `type: "tool_use"`

    default: tool_use

  - `id: string`

    pattern: ^[a-zA-Z0-9_-]+$

  - `input: BetaComputerWaitInput`

    Wait for a specified duration.

    - `duration: number`

      Duration to wait, in seconds.

      maximum: 300

  - `name: "wait"`

  - `toolset_name: "computer"`

  - `caller: optional BetaToolUseCaller`

    Which party invoked the tool call: the model directly, or a server tool on its behalf.

    - `BetaDirectCaller object`

      Tool invocation directly from the model.

      - `type: "direct"`

    - `BetaServerToolCaller object`

      Tool invocation generated by a server-side tool.

      - `type: "code_execution_20250825"`

      - `tool_id: string`

        pattern: ^srvtoolu_[a-zA-Z0-9_]+$

    - `BetaServerToolCaller20260120 object`

      - `type: "code_execution_20260120"`

      - `tool_id: string`

        pattern: ^srvtoolu_[a-zA-Z0-9_]+$

### Beta Computer Zoom Config

- `BetaComputerZoomConfig object`

  `zoom`'s config overrides.

  - `defer_loading: optional boolean or null`

    Defer loading for this member. Must resolve to the same value on every enabled member of the toolset.

  - `enabled: optional boolean or null`

    Whether this member is offered to the model. Default is per member, per the toolset's documentation. A member whose enabled resolves false is withheld from the served schema.

### Beta Computer Zoom Input

- `BetaComputerZoomInput object`

  Take a screenshot of a rectangular region. Region coordinates are in the
  full-screenshot space (not physical display pixels). The crop is scaled up to
  fill the image budget so fine details become legible.

  - `region: array of number`

    (x0, y0, x1, y1): The region to capture.

    minItems: 4, maxItems: 4

### Beta Computer Zoom Tool Use Block

- `BetaComputerZoomToolUseBlock object`

  - `type: "tool_use"`

    default: tool_use

  - `id: string`

    pattern: ^[a-zA-Z0-9_-]+$

  - `input: BetaComputerZoomInput`

    Take a screenshot of a rectangular region. Region coordinates are in the
    full-screenshot space (not physical display pixels). The crop is scaled up to
    fill the image budget so fine details become legible.

    - `region: array of number`

      (x0, y0, x1, y1): The region to capture.

      minItems: 4, maxItems: 4

  - `name: "zoom"`

  - `toolset_name: "computer"`

  - `caller: optional BetaToolUseCaller`

    Which party invoked the tool call: the model directly, or a server tool on its behalf.

    - `BetaDirectCaller object`

      Tool invocation directly from the model.

      - `type: "direct"`

    - `BetaServerToolCaller object`

      Tool invocation generated by a server-side tool.

      - `type: "code_execution_20250825"`

      - `tool_id: string`

        pattern: ^srvtoolu_[a-zA-Z0-9_]+$

    - `BetaServerToolCaller20260120 object`

      - `type: "code_execution_20260120"`

      - `tool_id: string`

        pattern: ^srvtoolu_[a-zA-Z0-9_]+$

### Beta Container

- `BetaContainer object`

  Information about the container used in the request (for the code execution tool)

  - `id: string`

    Identifier for the container used in this request

  - `expires_at: string`

    The time at which the container will expire.

    format: date-time

  - `skills: array of BetaContainerSkill or null`

    Skills loaded in the container

    - `type: "anthropic" or "custom"`

      Type of skill - either 'anthropic' (built-in) or 'custom' (user-defined)

      - `"anthropic"`

      - `"custom"`

    - `skill_id: string`

      Skill ID

      minLength: 1, maxLength: 64

    - `version: string`

      The resolved version: a skill version ID for custom skills.

      minLength: 1, maxLength: 64

### Beta Container Params

- `BetaContainerParams object`

  Container parameters with skills to be loaded.

  - `id: optional string or null`

    Container id

  - `skills: optional array of BetaSkillParams or null`

    List of skills to load in the container

    maxItems: 20

    - `type: "anthropic" or "custom"`

      Type of skill - either 'anthropic' (built-in) or 'custom' (user-defined)

      - `"anthropic"`

      - `"custom"`

    - `skill_id: string`

      Skill ID

      minLength: 1, maxLength: 64

    - `version: optional string`

      Skill version or 'latest' for most recent version

      minLength: 1, maxLength: 64

### Beta Container Skill

- `BetaContainerSkill object`

  A skill that was loaded in a container (response model).

  - `type: "anthropic" or "custom"`

    Type of skill - either 'anthropic' (built-in) or 'custom' (user-defined)

    - `"anthropic"`

    - `"custom"`

  - `skill_id: string`

    Skill ID

    minLength: 1, maxLength: 64

  - `version: string`

    The resolved version: a skill version ID for custom skills.

    minLength: 1, maxLength: 64

### Beta Container Upload Block

- `BetaContainerUploadBlock object`

  Response model for a file uploaded to the container.

  - `type: "container_upload"`

    default: container_upload

  - `file_id: string`

### Beta Container Upload Block Param

- `BetaContainerUploadBlockParam object`

  A content block that represents a file to be uploaded to the container
  Files uploaded via this block will be available in the container's input directory.

  - `type: "container_upload"`

  - `file_id: string`

  - `cache_control: optional BetaCacheControlEphemeral or null`

    Create a cache control breakpoint at this content block.

    - `type: "ephemeral"`

    - `ttl: optional "5m" or "1h"`

      The time-to-live for the cache control breakpoint.

      This may be one the following values:

      - `5m`: 5 minutes
      - `1h`: 1 hour

      Defaults to `5m`. See [prompt caching pricing](https://platform.claude.com/docs/en/build-with-claude/prompt-caching?sdk=http) for details.

      - `"5m"`

      - `"1h"`

### Beta Content Block

- `BetaContentBlock = BetaTextBlock or BetaThinkingBlock or BetaRedactedThinkingBlock or 15 more`

  - `BetaTextBlock object`

    - `type: "text"`

      default: text

    - `citations: array of BetaTextCitation or null`

      Citations supporting the text block.

      The type of citation returned will depend on the type of document being cited. Citing a PDF results in `page_location`, plain text results in `char_location`, and content document results in `content_block_location`.

      - `BetaCitationCharLocation object`

        - `type: "char_location"`

          default: char_location

        - `cited_text: string`

        - `document_index: number`

          minimum: 0

        - `document_title: string or null`

        - `end_char_index: number`

        - `file_id: string or null`

        - `start_char_index: number`

          minimum: 0

      - `BetaCitationPageLocation object`

        - `type: "page_location"`

          default: page_location

        - `cited_text: string`

        - `document_index: number`

          minimum: 0

        - `document_title: string or null`

        - `end_page_number: number`

        - `file_id: string or null`

        - `start_page_number: number`

          minimum: 1

      - `BetaCitationContentBlockLocation object`

        - `type: "content_block_location"`

          default: content_block_location

        - `cited_text: string`

          The full text of the cited block range, concatenated.

          Always equals the contents of `content[start_block_index:end_block_index]` joined together. The text block is the minimal citable unit; this field is never a substring of a single block. Not counted toward output tokens, and not counted toward input tokens when sent back in subsequent turns.

        - `document_index: number`

          minimum: 0

        - `document_title: string or null`

        - `end_block_index: number`

          Exclusive 0-based end index of the cited block range in the source's `content` array.

          Always greater than `start_block_index`; a single-block citation has `end_block_index = start_block_index + 1`.

        - `file_id: string or null`

        - `start_block_index: number`

          0-based index of the first cited block in the source's `content` array.

          minimum: 0

      - `BetaCitationsWebSearchResultLocation object`

        - `type: "web_search_result_location"`

          default: web_search_result_location

        - `cited_text: string`

        - `encrypted_index: string`

        - `title: string or null`

          maxLength: 512

        - `url: string`

      - `BetaCitationSearchResultLocation object`

        - `type: "search_result_location"`

          default: search_result_location

        - `cited_text: string`

          The full text of the cited block range, concatenated.

          Always equals the contents of `content[start_block_index:end_block_index]` joined together. The text block is the minimal citable unit; this field is never a substring of a single block. Not counted toward output tokens, and not counted toward input tokens when sent back in subsequent turns.

        - `end_block_index: number`

          Exclusive 0-based end index of the cited block range in the source's `content` array.

          Always greater than `start_block_index`; a single-block citation has `end_block_index = start_block_index + 1`.

        - `search_result_index: number`

          0-based index of the cited search result among all `search_result` content blocks in the request, in the order they appear across messages and tool results.

          Counted separately from `document_index`; server-side web search results are not included in this count.

          minimum: 0

        - `source: string`

        - `start_block_index: number`

          0-based index of the first cited block in the source's `content` array.

          minimum: 0

        - `title: string or null`

    - `text: string`

  - `BetaThinkingBlock object`

    - `type: "thinking"`

      default: thinking

    - `signature: string`

      A value used to verify that this thinking block was generated by Claude when it is passed back to the API.

      This is an opaque field and should not be interpreted or parsed. When passing thinking blocks back to the API (required when using tools with extended thinking), pass them back exactly as received, with this field intact.

      See [extended thinking](https://platform.claude.com/docs/en/build-with-claude/extended-thinking?sdk=http) for details.

    - `thinking: string`

      The text of Claude's thinking process for this block.

  - `BetaRedactedThinkingBlock object`

    - `type: "redacted_thinking"`

      default: redacted_thinking

    - `data: string`

      The contents of this redacted thinking block, returned when portions of the model's thinking were safety-redacted. This field is opaque and encrypted, with no readable content.

      Pass `redacted_thinking` blocks back to the API unchanged when continuing a multi-turn conversation.

      See [extended thinking](https://platform.claude.com/docs/en/build-with-claude/extended-thinking?sdk=http#redacted-thinking-blocks) for details.

  - `BetaToolUseBlock object`

    - `type: "tool_use"`

      default: tool_use

    - `id: string`

      pattern: ^[a-zA-Z0-9_-]+$

    - `input: map[unknown]`

    - `name: string`

      minLength: 1

    - `caller: optional BetaDirectCaller or BetaServerToolCaller or BetaServerToolCaller20260120`

      - `BetaDirectCaller object`

        Tool invocation directly from the model.

        - `type: "direct"`

      - `BetaServerToolCaller object`

        Tool invocation generated by a server-side tool.

        - `type: "code_execution_20250825"`

        - `tool_id: string`

          pattern: ^srvtoolu_[a-zA-Z0-9_]+$

      - `BetaServerToolCaller20260120 object`

        - `type: "code_execution_20260120"`

        - `tool_id: string`

          pattern: ^srvtoolu_[a-zA-Z0-9_]+$

    - `toolset_name: optional string or null`

      For a toolset member tool_use, the toolset family.

      minLength: 1, maxLength: 64, pattern: ^[a-zA-Z0-9_-]+$

  - `BetaServerToolUseBlock object`

    - `type: "server_tool_use"`

      default: server_tool_use

    - `id: string`

      pattern: ^srvtoolu_[a-zA-Z0-9_]+$

    - `input: map[unknown]`

    - `name: "advisor" or "web_search" or "web_fetch" or 5 more`

      - `"advisor"`

      - `"web_search"`

      - `"web_fetch"`

      - `"code_execution"`

      - `"bash_code_execution"`

      - `"text_editor_code_execution"`

      - `"tool_search_tool_regex"`

      - `"tool_search_tool_bm25"`

    - `caller: optional BetaDirectCaller or BetaServerToolCaller or BetaServerToolCaller20260120`

      - `BetaDirectCaller object`

        Tool invocation directly from the model.

      - `BetaServerToolCaller object`

        Tool invocation generated by a server-side tool.

      - `BetaServerToolCaller20260120 object`

  - `BetaWebSearchToolResultBlock object`

    - `type: "web_search_tool_result"`

      default: web_search_tool_result

    - `content: BetaWebSearchToolResultBlockContent`

      - `BetaWebSearchToolResultErrorObject object`

        - `type: "web_search_tool_result_error"`

          default: web_search_tool_result_error

        - `error_code: BetaWebSearchToolResultErrorCode`

          - `"invalid_tool_input"`

          - `"unavailable"`

          - `"max_uses_exceeded"`

          - `"too_many_requests"`

          - `"query_too_long"`

          - `"request_too_large"`

      - `array of BetaWebSearchResultBlock`

        - `type: "web_search_result"`

          default: web_search_result

        - `encrypted_content: string`

        - `page_age: string or null`

        - `title: string`

        - `url: string`

    - `tool_use_id: string`

      pattern: ^srvtoolu_[a-zA-Z0-9_]+$

    - `caller: optional BetaDirectCaller or BetaServerToolCaller or BetaServerToolCaller20260120`

      - `BetaDirectCaller object`

        Tool invocation directly from the model.

      - `BetaServerToolCaller object`

        Tool invocation generated by a server-side tool.

      - `BetaServerToolCaller20260120 object`

  - `BetaWebFetchToolResultBlock object`

    - `type: "web_fetch_tool_result"`

      default: web_fetch_tool_result

    - `content: BetaWebFetchToolResultErrorBlock or BetaWebFetchBlock`

      - `BetaWebFetchToolResultErrorBlock object`

        - `type: "web_fetch_tool_result_error"`

          default: web_fetch_tool_result_error

        - `error_code: BetaWebFetchToolResultErrorCode`

          - `"invalid_tool_input"`

          - `"url_too_long"`

          - `"url_not_allowed"`

          - `"url_not_in_prior_context"`

          - `"url_not_accessible"`

          - `"unsupported_content_type"`

          - `"too_many_requests"`

          - `"max_uses_exceeded"`

          - `"unavailable"`

          - `"content_too_large"`

      - `BetaWebFetchBlock object`

        - `type: "web_fetch_result"`

          default: web_fetch_result

        - `content: BetaDocumentBlock`

          - `type: "document"`

            default: document

          - `citations: BetaCitationConfig or null`

            Citation configuration for the document

            - `enabled: boolean`

              default: false

          - `source: BetaBase64PDFSource or BetaPlainTextSource`

            - `BetaBase64PDFSource object`

              - `type: "base64"`

              - `data: string`

                format: byte

              - `media_type: "application/pdf"`

            - `BetaPlainTextSource object`

              - `type: "text"`

              - `data: string`

              - `media_type: "text/plain"`

          - `title: string or null`

            The title of the document

        - `retrieved_at: string or null`

          ISO 8601 timestamp when the content was retrieved

        - `url: string`

          Fetched content URL

    - `tool_use_id: string`

      pattern: ^srvtoolu_[a-zA-Z0-9_]+$

    - `caller: optional BetaDirectCaller or BetaServerToolCaller or BetaServerToolCaller20260120`

      - `BetaDirectCaller object`

        Tool invocation directly from the model.

      - `BetaServerToolCaller object`

        Tool invocation generated by a server-side tool.

      - `BetaServerToolCaller20260120 object`

  - `BetaAdvisorToolResultBlock object`

    - `type: "advisor_tool_result"`

      default: advisor_tool_result

    - `content: BetaAdvisorToolResultErrorObject or BetaAdvisorResultBlock or BetaAdvisorRedactedResultBlock`

      - `BetaAdvisorToolResultErrorObject object`

        - `type: "advisor_tool_result_error"`

          default: advisor_tool_result_error

        - `error_code: "max_uses_exceeded" or "prompt_too_long" or "too_many_requests" or 4 more`

          - `"max_uses_exceeded"`

          - `"prompt_too_long"`

          - `"too_many_requests"`

          - `"overloaded"`

          - `"unavailable"`

          - `"execution_time_exceeded"`

          - `"model_not_found"`

      - `BetaAdvisorResultBlock object`

        - `type: "advisor_result"`

          default: advisor_result

        - `stop_reason: string or null`

          The advisor sub-inference's stop reason (same values as the top-level message `stop_reason`). `max_tokens` indicates the advisor's output was truncated at the tool's `max_tokens` value or the advisor model's policy cap.

        - `text: string`

      - `BetaAdvisorRedactedResultBlock object`

        - `type: "advisor_redacted_result"`

          default: advisor_redacted_result

        - `encrypted_content: string`

          Opaque blob containing the advisor's output. Round-trip verbatim; do not inspect or modify.

        - `stop_reason: string or null`

          The advisor sub-inference's stop reason (same values as the top-level message `stop_reason`).

    - `tool_use_id: string`

      pattern: ^srvtoolu_[a-zA-Z0-9_]+$

  - `BetaCodeExecutionToolResultBlock object`

    - `type: "code_execution_tool_result"`

      default: code_execution_tool_result

    - `content: BetaCodeExecutionToolResultBlockContent`

      - `BetaCodeExecutionToolResultErrorObject object`

        - `type: "code_execution_tool_result_error"`

          default: code_execution_tool_result_error

        - `error_code: BetaCodeExecutionToolResultErrorCode`

          - `"invalid_tool_input"`

          - `"unavailable"`

          - `"too_many_requests"`

          - `"execution_time_exceeded"`

      - `BetaCodeExecutionResultBlock object`

        - `type: "code_execution_result"`

          default: code_execution_result

        - `content: array of BetaCodeExecutionOutputBlock`

          - `type: "code_execution_output"`

            default: code_execution_output

          - `file_id: string`

        - `return_code: number`

        - `stderr: string`

        - `stdout: string`

      - `BetaEncryptedCodeExecutionResultBlock object`

        The output and exit code of Python code that Claude ran with the code execution tool, with standard output in encrypted form.

        The API returns this block in place of `code_execution_result` when the code called the web search tool.

        See the [programmatic tool calling guide](https://platform.claude.com/docs/en/agents-and-tools/tool-use/programmatic-tool-calling?sdk=http) to learn more about programmatic tool calling.

        - `type: "encrypted_code_execution_result"`

          default: encrypted_code_execution_result

        - `content: array of BetaCodeExecutionOutputBlock`

          - `type: "code_execution_output"`

            default: code_execution_output

          - `file_id: string`

        - `encrypted_stdout: string`

        - `return_code: number`

        - `stderr: string`

    - `tool_use_id: string`

      pattern: ^srvtoolu_[a-zA-Z0-9_]+$

  - `BetaBashCodeExecutionToolResultBlock object`

    - `type: "bash_code_execution_tool_result"`

      default: bash_code_execution_tool_result

    - `content: BetaBashCodeExecutionToolResultErrorObject or BetaBashCodeExecutionResultBlock`

      - `BetaBashCodeExecutionToolResultErrorObject object`

        - `type: "bash_code_execution_tool_result_error"`

          default: bash_code_execution_tool_result_error

        - `error_code: "invalid_tool_input" or "unavailable" or "too_many_requests" or 2 more`

          - `"invalid_tool_input"`

          - `"unavailable"`

          - `"too_many_requests"`

          - `"execution_time_exceeded"`

          - `"output_file_too_large"`

      - `BetaBashCodeExecutionResultBlock object`

        - `type: "bash_code_execution_result"`

          default: bash_code_execution_result

        - `content: array of BetaBashCodeExecutionOutputBlock`

          - `type: "bash_code_execution_output"`

            default: bash_code_execution_output

          - `file_id: string`

        - `return_code: number`

        - `stderr: string`

        - `stdout: string`

    - `tool_use_id: string`

      pattern: ^srvtoolu_[a-zA-Z0-9_]+$

  - `BetaTextEditorCodeExecutionToolResultBlock object`

    - `type: "text_editor_code_execution_tool_result"`

      default: text_editor_code_execution_tool_result

    - `content: BetaTextEditorCodeExecutionToolResultErrorObject or BetaTextEditorCodeExecutionViewResultBlock or BetaTextEditorCodeExecutionCreateResultBlock or BetaTextEditorCodeExecutionStrReplaceResultBlock`

      - `BetaTextEditorCodeExecutionToolResultErrorObject object`

        - `type: "text_editor_code_execution_tool_result_error"`

          default: text_editor_code_execution_tool_result_error

        - `error_code: "invalid_tool_input" or "unavailable" or "too_many_requests" or 2 more`

          - `"invalid_tool_input"`

          - `"unavailable"`

          - `"too_many_requests"`

          - `"execution_time_exceeded"`

          - `"file_not_found"`

        - `error_message: string or null`

      - `BetaTextEditorCodeExecutionViewResultBlock object`

        - `type: "text_editor_code_execution_view_result"`

          default: text_editor_code_execution_view_result

        - `content: string`

        - `file_type: "text" or "image" or "pdf"`

          - `"text"`

          - `"image"`

          - `"pdf"`

        - `num_lines: number or null`

        - `start_line: number or null`

        - `total_lines: number or null`

      - `BetaTextEditorCodeExecutionCreateResultBlock object`

        - `type: "text_editor_code_execution_create_result"`

          default: text_editor_code_execution_create_result

        - `is_file_update: boolean`

      - `BetaTextEditorCodeExecutionStrReplaceResultBlock object`

        - `type: "text_editor_code_execution_str_replace_result"`

          default: text_editor_code_execution_str_replace_result

        - `lines: array of string or null`

        - `new_lines: number or null`

        - `new_start: number or null`

        - `old_lines: number or null`

        - `old_start: number or null`

    - `tool_use_id: string`

      pattern: ^srvtoolu_[a-zA-Z0-9_]+$

  - `BetaToolSearchToolResultBlock object`

    - `type: "tool_search_tool_result"`

      default: tool_search_tool_result

    - `content: BetaToolSearchToolResultErrorObject or BetaToolSearchToolSearchResultBlock`

      - `BetaToolSearchToolResultErrorObject object`

        - `type: "tool_search_tool_result_error"`

          default: tool_search_tool_result_error

        - `error_code: "invalid_tool_input" or "unavailable" or "too_many_requests" or "execution_time_exceeded"`

          - `"invalid_tool_input"`

          - `"unavailable"`

          - `"too_many_requests"`

          - `"execution_time_exceeded"`

        - `error_message: string or null`

      - `BetaToolSearchToolSearchResultBlock object`

        - `type: "tool_search_tool_search_result"`

          default: tool_search_tool_search_result

        - `tool_references: array of BetaToolReferenceBlock`

          - `type: "tool_reference"`

            default: tool_reference

          - `tool_name: string`

            minLength: 1, maxLength: 256, pattern: ^[a-zA-Z0-9_-]{1,256}$

    - `tool_use_id: string`

      pattern: ^srvtoolu_[a-zA-Z0-9_]+$

  - `BetaMCPToolUseBlock object`

    - `type: "mcp_tool_use"`

      default: mcp_tool_use

    - `id: string`

      pattern: ^[a-zA-Z0-9_-]+$

    - `input: map[unknown]`

    - `name: string`

      The name of the MCP tool

    - `server_name: string`

      The name of the MCP server

  - `BetaMCPToolResultBlock object`

    - `type: "mcp_tool_result"`

      default: mcp_tool_result

    - `content: string or array of BetaMCPToolResultContent`

      - `string`

      - `BetaMCPToolResultBlockContent = array of BetaMCPToolResultContent`

        - `BetaTextBlock object`

        - `BetaMCPToolResultImageBlock object`

          An image that an MCP tool returned. A `text` block takes the place of an image that is left out.

          - `type: "image"`

            default: image

          - `source: BetaBase64ImageSource`

            The image's media type and base64 data.

            - `BetaBase64ImageSource object`

              - `type: "base64"`

              - `data: string`

                format: byte

              - `media_type: "image/jpeg" or "image/png" or "image/gif" or "image/webp"`

                - `"image/jpeg"`

                - `"image/png"`

                - `"image/gif"`

                - `"image/webp"`

    - `is_error: boolean`

      default: false

    - `tool_use_id: string`

      pattern: ^[a-zA-Z0-9_-]+$

  - `BetaContainerUploadBlock object`

    Response model for a file uploaded to the container.

    - `type: "container_upload"`

      default: container_upload

    - `file_id: string`

  - `BetaCompactionBlock object`

    A summary that stands in for the messages it summarizes.

    A block that carries a `signature` (the compact-2026-09-04 beta) never has
    null content. A block without a `signature` has null content when no
    summary was produced. A block with null content can be sent back as
    returned, and the server ignores it.

    - `type: "compaction"`

      default: compaction

    - `content: string or null`

      The summary text, or null when no summary was produced. Never null on a block that carries a `signature`.

    - `encrypted_content: string or null`

      Opaque metadata from prior compaction, to be round-tripped verbatim

    - `signature: optional string or null`

      Signature over the summary, to be sent back with the block verbatim

    - `tool_changes: optional array of BetaResponseToolAdditionBlock or BetaResponseToolRemovalBlock or null`

      Under compact-2026-09-04, the `tool_addition` and `tool_removal` blocks that take the request's `tools` to the tool set in effect when the summarized messages end. Absent, never `[]`, when those messages held no tool block or the server did not record the changes. The request's `tools` then apply after the summary, and a caller that still needs the changes sends them itself in a `role: "system"` message after the block. Send the block back unchanged. `null` and `[]` sent back mean absent.

      - `BetaResponseToolAdditionBlock object`

        An entry of a `compaction` block's `tool_changes`: a tool the
        compacted range made available, as a reference to a `tools` entry or
        MCP toolset, or as the tool definition in effect at the end of the
        range, by value. Send it back unchanged.

        - `type: "tool_addition"`

          default: tool_addition

        - `tool: BetaResponseToolChangeToolReference or BetaResponseToolChangeMCPToolReference or BetaResponseToolChangeMCPToolsetReference or BetaToolChangeToolDefinition`

          The tool made available: a reference to a `tools` entry or MCP toolset, or a `tool_definition` carrying the definition by value.

          - `BetaResponseToolChangeToolReference object`

            Reference to a single tool, by the name the model uses to call it, as
            a `compaction` block's `tool_changes` entry reports it: a tool
            declared in `tools` or defined by an earlier `tool_addition` block.
            Send it back unchanged with the block.

            - `type: "tool_reference"`

              default: tool_reference

            - `name: string`

          - `BetaResponseToolChangeMCPToolReference object`

            Reference to a single MCP tool, by its server and its name on that
            server, as a `compaction` block's `tool_changes` entry reports it.
            Send it back unchanged with the block.

            - `type: "mcp_tool_reference"`

              default: mcp_tool_reference

            - `name: string`

            - `server_name: string`

          - `BetaResponseToolChangeMCPToolsetReference object`

            Reference to every tool in the named MCP server's toolset, as a
            `compaction` block's `tool_changes` entry reports it. Send it back
            unchanged with the block.

            - `type: "mcp_toolset_reference"`

              default: mcp_toolset_reference

            - `server_name: string`

          - `BetaToolChangeToolDefinition object`

            A tool defined by value, as a `compaction` block's `tool_changes` entry
            reports it: `definition` is the tool's definition as it was sent, in the
            form of a `tools` entry, without `cache_control`. Send it back unchanged
            with the block.

            - `type: "tool_definition"`

              default: tool_definition

            - `definition: BetaResponseToolUnion`

              - `BetaResponseTool object`

                A custom tool definition, as sent.

                - `type: optional "custom" or null`

                - `input_schema: BetaResponseToolInputSchema`

                  [JSON schema](https://json-schema.org/draft/2020-12) for this tool's input.

                  This defines the shape of the `input` that your tool accepts and that the model will produce.

                  - `type: "object"`

                  - `properties: optional map[unknown] or null`

                  - `required: optional array of string or null`

                - `name: string`

                  Name of the tool.

                  This is how the tool will be called by the model and in `tool_use` blocks.

                  minLength: 1, maxLength: 128, pattern: ^[a-zA-Z0-9_-]{1,128}$

                - `allowed_callers: optional array of "direct" or "code_execution_20250825" or "code_execution_20260120" or "code_execution_20260521"`

                  - `"direct"`

                  - `"code_execution_20250825"`

                  - `"code_execution_20260120"`

                  - `"code_execution_20260521"`

                - `defer_loading: optional boolean`

                  If true, tool will not be included in initial system prompt. Only loaded when returned via tool_reference from tool search.

                - `description: optional string`

                  Description of what this tool does.

                  Tool descriptions should be as detailed as possible. The more information that the model has about what the tool is and how to use it, the better it will perform. You can use natural language descriptions to reinforce important aspects of the tool input JSON schema.

                - `eager_input_streaming: optional boolean or null`

                  Enable eager input streaming for this tool. When true, tool input parameters will be streamed incrementally as they are generated, and types will be inferred on-the-fly rather than buffering the full JSON output. When false, streaming is disabled for this tool even if the fine-grained-tool-streaming beta is active. When null (default), uses the default behavior based on beta headers.

                - `input_examples: optional array of map[unknown]`

                - `strict: optional boolean`

                  When true, guarantees schema validation on tool names and inputs

              - `BetaToolBash20241022 object`

                - `type: "bash_20241022"`

                - `name: "bash"`

                  Name of the tool.

                  This is how the tool will be called by the model and in `tool_use` blocks.

                - `allowed_callers: optional array of "direct" or "code_execution_20250825" or "code_execution_20260120" or "code_execution_20260521"`

                  - `"direct"`

                  - `"code_execution_20250825"`

                  - `"code_execution_20260120"`

                  - `"code_execution_20260521"`

                - `cache_control: optional BetaCacheControlEphemeral or null`

                  Create a cache control breakpoint at this content block.

                  - `type: "ephemeral"`

                  - `ttl: optional "5m" or "1h"`

                    The time-to-live for the cache control breakpoint.

                    This may be one the following values:

                    - `5m`: 5 minutes
                    - `1h`: 1 hour

                    Defaults to `5m`. See [prompt caching pricing](https://platform.claude.com/docs/en/build-with-claude/prompt-caching?sdk=http) for details.

                    - `"5m"`

                    - `"1h"`

                - `defer_loading: optional boolean`

                  If true, tool will not be included in initial system prompt. Only loaded when returned via tool_reference from tool search.

                - `input_examples: optional array of map[unknown]`

                - `strict: optional boolean`

                  When true, guarantees schema validation on tool names and inputs

              - `BetaToolBash20250124 object`

                - `type: "bash_20250124"`

                - `name: "bash"`

                  Name of the tool.

                  This is how the tool will be called by the model and in `tool_use` blocks.

                - `allowed_callers: optional array of "direct" or "code_execution_20250825" or "code_execution_20260120" or "code_execution_20260521"`

                  - `"direct"`

                  - `"code_execution_20250825"`

                  - `"code_execution_20260120"`

                  - `"code_execution_20260521"`

                - `cache_control: optional BetaCacheControlEphemeral or null`

                  Create a cache control breakpoint at this content block.

                - `defer_loading: optional boolean`

                  If true, tool will not be included in initial system prompt. Only loaded when returned via tool_reference from tool search.

                - `input_examples: optional array of map[unknown]`

                - `strict: optional boolean`

                  When true, guarantees schema validation on tool names and inputs

              - `BetaCodeExecutionTool20250522 object`

                - `type: "code_execution_20250522"`

                - `name: "code_execution"`

                  Name of the tool.

                  This is how the tool will be called by the model and in `tool_use` blocks.

                - `allowed_callers: optional array of "direct" or "code_execution_20250825" or "code_execution_20260120" or "code_execution_20260521"`

                  - `"direct"`

                  - `"code_execution_20250825"`

                  - `"code_execution_20260120"`

                  - `"code_execution_20260521"`

                - `cache_control: optional BetaCacheControlEphemeral or null`

                  Create a cache control breakpoint at this content block.

                - `defer_loading: optional boolean`

                  If true, tool will not be included in initial system prompt. Only loaded when returned via tool_reference from tool search.

                - `strict: optional boolean`

                  When true, guarantees schema validation on tool names and inputs

              - `BetaCodeExecutionTool20250825 object`

                - `type: "code_execution_20250825"`

                - `name: "code_execution"`

                  Name of the tool.

                  This is how the tool will be called by the model and in `tool_use` blocks.

                - `allowed_callers: optional array of "direct" or "code_execution_20250825" or "code_execution_20260120" or "code_execution_20260521"`

                  - `"direct"`

                  - `"code_execution_20250825"`

                  - `"code_execution_20260120"`

                  - `"code_execution_20260521"`

                - `cache_control: optional BetaCacheControlEphemeral or null`

                  Create a cache control breakpoint at this content block.

                - `defer_loading: optional boolean`

                  If true, tool will not be included in initial system prompt. Only loaded when returned via tool_reference from tool search.

                - `strict: optional boolean`

                  When true, guarantees schema validation on tool names and inputs

              - `BetaCodeExecutionTool20260120 object`

                A `tools` entry for the code execution tool, version `code_execution_20260120`. It adds REPL state persistence to version `code_execution_20250825`.

                REPL state persistence applies with programmatic tool calling. With it, the Python interpreter state, such as variable bindings, persists across requests that reuse the container.

                See the [code execution tool guide](https://platform.claude.com/docs/en/agents-and-tools/tool-use/code-execution-tool?sdk=http#tool-versions) to learn what each tool version adds.

                - `type: "code_execution_20260120"`

                - `name: "code_execution"`

                  Name of the tool.

                  This is how the tool will be called by the model and in `tool_use` blocks.

                - `allowed_callers: optional array of "direct" or "code_execution_20250825" or "code_execution_20260120" or "code_execution_20260521"`

                  - `"direct"`

                  - `"code_execution_20250825"`

                  - `"code_execution_20260120"`

                  - `"code_execution_20260521"`

                - `cache_control: optional BetaCacheControlEphemeral or null`

                  Create a cache control breakpoint at this content block.

                - `defer_loading: optional boolean`

                  If true, tool will not be included in initial system prompt. Only loaded when returned via tool_reference from tool search.

                - `strict: optional boolean`

                  When true, guarantees schema validation on tool names and inputs

              - `BetaCodeExecutionTool20260521 object`

                Code execution tool with REPL state persistence.

                - `type: "code_execution_20260521"`

                - `name: "code_execution"`

                  Name of the tool.

                  This is how the tool will be called by the model and in `tool_use` blocks.

                - `allowed_callers: optional array of "direct" or "code_execution_20250825" or "code_execution_20260120" or "code_execution_20260521"`

                  - `"direct"`

                  - `"code_execution_20250825"`

                  - `"code_execution_20260120"`

                  - `"code_execution_20260521"`

                - `cache_control: optional BetaCacheControlEphemeral or null`

                  Create a cache control breakpoint at this content block.

                - `defer_loading: optional boolean`

                  If true, tool will not be included in initial system prompt. Only loaded when returned via tool_reference from tool search.

                - `strict: optional boolean`

                  When true, guarantees schema validation on tool names and inputs

              - `BetaBrowserToolset20260801 object`

                The browser toolset: a single `tools[]` entry (carrying no
                `name`) that declares the browser tool family. The model is served
                the family's tool with any members disabled via `configs` removed
                from its schema.

                - `type: "browser_toolset_20260801"`

                - `cache_control: optional BetaCacheControlEphemeral or null`

                  Create a cache control breakpoint at this content block.

                - `configs: optional BetaBrowserToolsetConfigs or null`

                  Sparse per-member overrides, keyed by member name. Absent, null, and {} are equivalent; a member's defaults apply wherever its key is absent.

                  - `type: optional BetaBrowserTypeConfig or null`

                    `type`'s config overrides.

                    - `defer_loading: optional boolean or null`

                      Defer loading for this member. Must resolve to the same value on every enabled member of the toolset.

                    - `enabled: optional boolean or null`

                      Whether this member is offered to the model. Default is per member, per the toolset's documentation. A member whose enabled resolves false is withheld from the served schema.

                  - `close_tab: optional BetaBrowserCloseTabConfig or null`

                    `close_tab`'s config overrides.

                    - `defer_loading: optional boolean or null`

                      Defer loading for this member. Must resolve to the same value on every enabled member of the toolset.

                    - `enabled: optional boolean or null`

                      Whether this member is offered to the model. Default is per member, per the toolset's documentation. A member whose enabled resolves false is withheld from the served schema.

                  - `double_click: optional BetaBrowserDoubleClickConfig or null`

                    `double_click`'s config overrides.

                    - `defer_loading: optional boolean or null`

                      Defer loading for this member. Must resolve to the same value on every enabled member of the toolset.

                    - `enabled: optional boolean or null`

                      Whether this member is offered to the model. Default is per member, per the toolset's documentation. A member whose enabled resolves false is withheld from the served schema.

                  - `file_upload: optional BetaBrowserFileUploadConfig or null`

                    `file_upload`'s config overrides.

                    - `defer_loading: optional boolean or null`

                      Defer loading for this member. Must resolve to the same value on every enabled member of the toolset.

                    - `enabled: optional boolean or null`

                      Whether this member is offered to the model. Default is per member, per the toolset's documentation. A member whose enabled resolves false is withheld from the served schema.

                  - `find: optional BetaBrowserFindConfig or null`

                    `find`'s config overrides.

                    - `defer_loading: optional boolean or null`

                      Defer loading for this member. Must resolve to the same value on every enabled member of the toolset.

                    - `enabled: optional boolean or null`

                      Whether this member is offered to the model. Default is per member, per the toolset's documentation. A member whose enabled resolves false is withheld from the served schema.

                  - `form_input: optional BetaBrowserFormInputConfig or null`

                    `form_input`'s config overrides.

                    - `defer_loading: optional boolean or null`

                      Defer loading for this member. Must resolve to the same value on every enabled member of the toolset.

                    - `enabled: optional boolean or null`

                      Whether this member is offered to the model. Default is per member, per the toolset's documentation. A member whose enabled resolves false is withheld from the served schema.

                  - `get_page_text: optional BetaBrowserGetPageTextConfig or null`

                    `get_page_text`'s config overrides.

                    - `defer_loading: optional boolean or null`

                      Defer loading for this member. Must resolve to the same value on every enabled member of the toolset.

                    - `enabled: optional boolean or null`

                      Whether this member is offered to the model. Default is per member, per the toolset's documentation. A member whose enabled resolves false is withheld from the served schema.

                  - `hold_key: optional BetaBrowserHoldKeyConfig or null`

                    `hold_key`'s config overrides.

                    - `defer_loading: optional boolean or null`

                      Defer loading for this member. Must resolve to the same value on every enabled member of the toolset.

                    - `enabled: optional boolean or null`

                      Whether this member is offered to the model. Default is per member, per the toolset's documentation. A member whose enabled resolves false is withheld from the served schema.

                  - `hover: optional BetaBrowserHoverConfig or null`

                    `hover`'s config overrides.

                    - `defer_loading: optional boolean or null`

                      Defer loading for this member. Must resolve to the same value on every enabled member of the toolset.

                    - `enabled: optional boolean or null`

                      Whether this member is offered to the model. Default is per member, per the toolset's documentation. A member whose enabled resolves false is withheld from the served schema.

                  - `javascript_exec: optional BetaBrowserJavaScriptExecConfig or null`

                    `javascript_exec`'s config overrides.

                    - `defer_loading: optional boolean or null`

                      Defer loading for this member. Must resolve to the same value on every enabled member of the toolset.

                    - `enabled: optional boolean or null`

                      Whether this member is offered to the model. Default is per member, per the toolset's documentation. A member whose enabled resolves false is withheld from the served schema.

                  - `key: optional BetaBrowserKeyConfig or null`

                    `key`'s config overrides.

                    - `defer_loading: optional boolean or null`

                      Defer loading for this member. Must resolve to the same value on every enabled member of the toolset.

                    - `enabled: optional boolean or null`

                      Whether this member is offered to the model. Default is per member, per the toolset's documentation. A member whose enabled resolves false is withheld from the served schema.

                  - `left_click: optional BetaBrowserLeftClickConfig or null`

                    `left_click`'s config overrides.

                    - `defer_loading: optional boolean or null`

                      Defer loading for this member. Must resolve to the same value on every enabled member of the toolset.

                    - `enabled: optional boolean or null`

                      Whether this member is offered to the model. Default is per member, per the toolset's documentation. A member whose enabled resolves false is withheld from the served schema.

                  - `left_click_drag: optional BetaBrowserLeftClickDragConfig or null`

                    `left_click_drag`'s config overrides.

                    - `defer_loading: optional boolean or null`

                      Defer loading for this member. Must resolve to the same value on every enabled member of the toolset.

                    - `enabled: optional boolean or null`

                      Whether this member is offered to the model. Default is per member, per the toolset's documentation. A member whose enabled resolves false is withheld from the served schema.

                  - `left_mouse_down: optional BetaBrowserLeftMouseDownConfig or null`

                    `left_mouse_down`'s config overrides.

                    - `defer_loading: optional boolean or null`

                      Defer loading for this member. Must resolve to the same value on every enabled member of the toolset.

                    - `enabled: optional boolean or null`

                      Whether this member is offered to the model. Default is per member, per the toolset's documentation. A member whose enabled resolves false is withheld from the served schema.

                  - `left_mouse_up: optional BetaBrowserLeftMouseUpConfig or null`

                    `left_mouse_up`'s config overrides.

                    - `defer_loading: optional boolean or null`

                      Defer loading for this member. Must resolve to the same value on every enabled member of the toolset.

                    - `enabled: optional boolean or null`

                      Whether this member is offered to the model. Default is per member, per the toolset's documentation. A member whose enabled resolves false is withheld from the served schema.

                  - `list_tabs: optional BetaBrowserListTabsConfig or null`

                    `list_tabs`'s config overrides.

                    - `defer_loading: optional boolean or null`

                      Defer loading for this member. Must resolve to the same value on every enabled member of the toolset.

                    - `enabled: optional boolean or null`

                      Whether this member is offered to the model. Default is per member, per the toolset's documentation. A member whose enabled resolves false is withheld from the served schema.

                  - `middle_click: optional BetaBrowserMiddleClickConfig or null`

                    `middle_click`'s config overrides.

                    - `defer_loading: optional boolean or null`

                      Defer loading for this member. Must resolve to the same value on every enabled member of the toolset.

                    - `enabled: optional boolean or null`

                      Whether this member is offered to the model. Default is per member, per the toolset's documentation. A member whose enabled resolves false is withheld from the served schema.

                  - `mouse_move: optional BetaBrowserMouseMoveConfig or null`

                    `mouse_move`'s config overrides.

                    - `defer_loading: optional boolean or null`

                      Defer loading for this member. Must resolve to the same value on every enabled member of the toolset.

                    - `enabled: optional boolean or null`

                      Whether this member is offered to the model. Default is per member, per the toolset's documentation. A member whose enabled resolves false is withheld from the served schema.

                  - `navigate: optional BetaBrowserNavigateConfig or null`

                    `navigate`'s config overrides.

                    - `defer_loading: optional boolean or null`

                      Defer loading for this member. Must resolve to the same value on every enabled member of the toolset.

                    - `enabled: optional boolean or null`

                      Whether this member is offered to the model. Default is per member, per the toolset's documentation. A member whose enabled resolves false is withheld from the served schema.

                  - `new_tab: optional BetaBrowserNewTabConfig or null`

                    `new_tab`'s config overrides.

                    - `defer_loading: optional boolean or null`

                      Defer loading for this member. Must resolve to the same value on every enabled member of the toolset.

                    - `enabled: optional boolean or null`

                      Whether this member is offered to the model. Default is per member, per the toolset's documentation. A member whose enabled resolves false is withheld from the served schema.

                  - `read_console: optional BetaBrowserReadConsoleConfig or null`

                    `read_console`'s config overrides.

                    - `defer_loading: optional boolean or null`

                      Defer loading for this member. Must resolve to the same value on every enabled member of the toolset.

                    - `enabled: optional boolean or null`

                      Whether this member is offered to the model. Default is per member, per the toolset's documentation. A member whose enabled resolves false is withheld from the served schema.

                  - `read_network: optional BetaBrowserReadNetworkConfig or null`

                    `read_network`'s config overrides.

                    - `defer_loading: optional boolean or null`

                      Defer loading for this member. Must resolve to the same value on every enabled member of the toolset.

                    - `enabled: optional boolean or null`

                      Whether this member is offered to the model. Default is per member, per the toolset's documentation. A member whose enabled resolves false is withheld from the served schema.

                  - `read_page: optional BetaBrowserReadPageConfig or null`

                    `read_page`'s config overrides.

                    - `defer_loading: optional boolean or null`

                      Defer loading for this member. Must resolve to the same value on every enabled member of the toolset.

                    - `enabled: optional boolean or null`

                      Whether this member is offered to the model. Default is per member, per the toolset's documentation. A member whose enabled resolves false is withheld from the served schema.

                  - `right_click: optional BetaBrowserRightClickConfig or null`

                    `right_click`'s config overrides.

                    - `defer_loading: optional boolean or null`

                      Defer loading for this member. Must resolve to the same value on every enabled member of the toolset.

                    - `enabled: optional boolean or null`

                      Whether this member is offered to the model. Default is per member, per the toolset's documentation. A member whose enabled resolves false is withheld from the served schema.

                  - `screenshot: optional BetaBrowserScreenshotConfig or null`

                    `screenshot`'s config overrides.

                    - `defer_loading: optional boolean or null`

                      Defer loading for this member. Must resolve to the same value on every enabled member of the toolset.

                    - `enabled: optional boolean or null`

                      Whether this member is offered to the model. Default is per member, per the toolset's documentation. A member whose enabled resolves false is withheld from the served schema.

                  - `scroll: optional BetaBrowserScrollConfig or null`

                    `scroll`'s config overrides.

                    - `defer_loading: optional boolean or null`

                      Defer loading for this member. Must resolve to the same value on every enabled member of the toolset.

                    - `enabled: optional boolean or null`

                      Whether this member is offered to the model. Default is per member, per the toolset's documentation. A member whose enabled resolves false is withheld from the served schema.

                  - `scroll_to: optional BetaBrowserScrollToConfig or null`

                    `scroll_to`'s config overrides.

                    - `defer_loading: optional boolean or null`

                      Defer loading for this member. Must resolve to the same value on every enabled member of the toolset.

                    - `enabled: optional boolean or null`

                      Whether this member is offered to the model. Default is per member, per the toolset's documentation. A member whose enabled resolves false is withheld from the served schema.

                  - `switch_tab: optional BetaBrowserSwitchTabConfig or null`

                    `switch_tab`'s config overrides.

                    - `defer_loading: optional boolean or null`

                      Defer loading for this member. Must resolve to the same value on every enabled member of the toolset.

                    - `enabled: optional boolean or null`

                      Whether this member is offered to the model. Default is per member, per the toolset's documentation. A member whose enabled resolves false is withheld from the served schema.

                  - `triple_click: optional BetaBrowserTripleClickConfig or null`

                    `triple_click`'s config overrides.

                    - `defer_loading: optional boolean or null`

                      Defer loading for this member. Must resolve to the same value on every enabled member of the toolset.

                    - `enabled: optional boolean or null`

                      Whether this member is offered to the model. Default is per member, per the toolset's documentation. A member whose enabled resolves false is withheld from the served schema.

                  - `wait: optional BetaBrowserWaitConfig or null`

                    `wait`'s config overrides.

                    - `defer_loading: optional boolean or null`

                      Defer loading for this member. Must resolve to the same value on every enabled member of the toolset.

                    - `enabled: optional boolean or null`

                      Whether this member is offered to the model. Default is per member, per the toolset's documentation. A member whose enabled resolves false is withheld from the served schema.

                  - `zoom: optional BetaBrowserZoomConfig or null`

                    `zoom`'s config overrides.

                    - `defer_loading: optional boolean or null`

                      Defer loading for this member. Must resolve to the same value on every enabled member of the toolset.

                    - `enabled: optional boolean or null`

                      Whether this member is offered to the model. Default is per member, per the toolset's documentation. A member whose enabled resolves false is withheld from the served schema.

              - `BetaToolComputerUse20241022 object`

                - `type: "computer_20241022"`

                - `display_height_px: number`

                  The height of the display in pixels.

                  minimum: 1

                - `display_width_px: number`

                  The width of the display in pixels.

                  minimum: 1

                - `name: "computer"`

                  Name of the tool.

                  This is how the tool will be called by the model and in `tool_use` blocks.

                - `allowed_callers: optional array of "direct" or "code_execution_20250825" or "code_execution_20260120" or "code_execution_20260521"`

                  - `"direct"`

                  - `"code_execution_20250825"`

                  - `"code_execution_20260120"`

                  - `"code_execution_20260521"`

                - `cache_control: optional BetaCacheControlEphemeral or null`

                  Create a cache control breakpoint at this content block.

                - `defer_loading: optional boolean`

                  If true, tool will not be included in initial system prompt. Only loaded when returned via tool_reference from tool search.

                - `display_number: optional number or null`

                  The X11 display number (e.g. 0, 1) for the display.

                  minimum: 0

                - `input_examples: optional array of map[unknown]`

                - `strict: optional boolean`

                  When true, guarantees schema validation on tool names and inputs

              - `BetaMemoryTool20250818 object`

                - `type: "memory_20250818"`

                - `name: "memory"`

                  Name of the tool.

                  This is how the tool will be called by the model and in `tool_use` blocks.

                - `allowed_callers: optional array of "direct" or "code_execution_20250825" or "code_execution_20260120" or "code_execution_20260521"`

                  - `"direct"`

                  - `"code_execution_20250825"`

                  - `"code_execution_20260120"`

                  - `"code_execution_20260521"`

                - `cache_control: optional BetaCacheControlEphemeral or null`

                  Create a cache control breakpoint at this content block.

                - `defer_loading: optional boolean`

                  If true, tool will not be included in initial system prompt. Only loaded when returned via tool_reference from tool search.

                - `input_examples: optional array of map[unknown]`

                - `strict: optional boolean`

                  When true, guarantees schema validation on tool names and inputs

              - `BetaToolComputerUse20250124 object`

                - `type: "computer_20250124"`

                - `display_height_px: number`

                  The height of the display in pixels.

                  minimum: 1

                - `display_width_px: number`

                  The width of the display in pixels.

                  minimum: 1

                - `name: "computer"`

                  Name of the tool.

                  This is how the tool will be called by the model and in `tool_use` blocks.

                - `allowed_callers: optional array of "direct" or "code_execution_20250825" or "code_execution_20260120" or "code_execution_20260521"`

                  - `"direct"`

                  - `"code_execution_20250825"`

                  - `"code_execution_20260120"`

                  - `"code_execution_20260521"`

                - `cache_control: optional BetaCacheControlEphemeral or null`

                  Create a cache control breakpoint at this content block.

                - `defer_loading: optional boolean`

                  If true, tool will not be included in initial system prompt. Only loaded when returned via tool_reference from tool search.

                - `display_number: optional number or null`

                  The X11 display number (e.g. 0, 1) for the display.

                  minimum: 0

                - `input_examples: optional array of map[unknown]`

                - `strict: optional boolean`

                  When true, guarantees schema validation on tool names and inputs

              - `BetaToolTextEditor20241022 object`

                - `type: "text_editor_20241022"`

                - `name: "str_replace_editor"`

                  Name of the tool.

                  This is how the tool will be called by the model and in `tool_use` blocks.

                - `allowed_callers: optional array of "direct" or "code_execution_20250825" or "code_execution_20260120" or "code_execution_20260521"`

                  - `"direct"`

                  - `"code_execution_20250825"`

                  - `"code_execution_20260120"`

                  - `"code_execution_20260521"`

                - `cache_control: optional BetaCacheControlEphemeral or null`

                  Create a cache control breakpoint at this content block.

                - `defer_loading: optional boolean`

                  If true, tool will not be included in initial system prompt. Only loaded when returned via tool_reference from tool search.

                - `input_examples: optional array of map[unknown]`

                - `strict: optional boolean`

                  When true, guarantees schema validation on tool names and inputs

              - `BetaToolComputerUse20251124 object`

                - `type: "computer_20251124"`

                - `display_height_px: number`

                  The height of the display in pixels.

                  minimum: 1

                - `display_width_px: number`

                  The width of the display in pixels.

                  minimum: 1

                - `name: "computer"`

                  Name of the tool.

                  This is how the tool will be called by the model and in `tool_use` blocks.

                - `allowed_callers: optional array of "direct" or "code_execution_20250825" or "code_execution_20260120" or "code_execution_20260521"`

                  - `"direct"`

                  - `"code_execution_20250825"`

                  - `"code_execution_20260120"`

                  - `"code_execution_20260521"`

                - `cache_control: optional BetaCacheControlEphemeral or null`

                  Create a cache control breakpoint at this content block.

                - `defer_loading: optional boolean`

                  If true, tool will not be included in initial system prompt. Only loaded when returned via tool_reference from tool search.

                - `display_number: optional number or null`

                  The X11 display number (e.g. 0, 1) for the display.

                  minimum: 0

                - `enable_zoom: optional boolean`

                  Whether to enable an action to take a zoomed-in screenshot of the screen.

                - `input_examples: optional array of map[unknown]`

                - `strict: optional boolean`

                  When true, guarantees schema validation on tool names and inputs

              - `BetaComputerToolset20260801 object`

                The computer toolset: a single `tools[]` entry (carrying no
                `name`) that declares the computer tool family. The model is
                served the family's tool with any members disabled via `configs`
                removed from its schema. Every member is enabled by default, zoom
                included. The single-tool options `display_number` and
                `enable_zoom` are not fields of a toolset entry — it carries only
                `type`, `configs`, and `cache_control`; zoom is controlled
                via `configs.zoom.enabled`.

                - `type: "computer_toolset_20260801"`

                - `cache_control: optional BetaCacheControlEphemeral or null`

                  Create a cache control breakpoint at this content block.

                - `configs: optional BetaComputerToolsetConfigs or null`

                  Sparse per-member overrides, keyed by member name. Absent, null, and {} are equivalent; a member's defaults apply wherever its key is absent.

                  - `type: optional BetaComputerTypeConfig or null`

                    `type`'s config overrides.

                    - `defer_loading: optional boolean or null`

                      Defer loading for this member. Must resolve to the same value on every enabled member of the toolset.

                    - `enabled: optional boolean or null`

                      Whether this member is offered to the model. Default is per member, per the toolset's documentation. A member whose enabled resolves false is withheld from the served schema.

                  - `cursor_position: optional BetaComputerCursorPositionConfig or null`

                    `cursor_position`'s config overrides.

                    - `defer_loading: optional boolean or null`

                      Defer loading for this member. Must resolve to the same value on every enabled member of the toolset.

                    - `enabled: optional boolean or null`

                      Whether this member is offered to the model. Default is per member, per the toolset's documentation. A member whose enabled resolves false is withheld from the served schema.

                  - `double_click: optional BetaComputerDoubleClickConfig or null`

                    `double_click`'s config overrides.

                    - `defer_loading: optional boolean or null`

                      Defer loading for this member. Must resolve to the same value on every enabled member of the toolset.

                    - `enabled: optional boolean or null`

                      Whether this member is offered to the model. Default is per member, per the toolset's documentation. A member whose enabled resolves false is withheld from the served schema.

                  - `hold_key: optional BetaComputerHoldKeyConfig or null`

                    `hold_key`'s config overrides.

                    - `defer_loading: optional boolean or null`

                      Defer loading for this member. Must resolve to the same value on every enabled member of the toolset.

                    - `enabled: optional boolean or null`

                      Whether this member is offered to the model. Default is per member, per the toolset's documentation. A member whose enabled resolves false is withheld from the served schema.

                  - `key: optional BetaComputerKeyConfig or null`

                    `key`'s config overrides.

                    - `defer_loading: optional boolean or null`

                      Defer loading for this member. Must resolve to the same value on every enabled member of the toolset.

                    - `enabled: optional boolean or null`

                      Whether this member is offered to the model. Default is per member, per the toolset's documentation. A member whose enabled resolves false is withheld from the served schema.

                  - `left_click: optional BetaComputerLeftClickConfig or null`

                    `left_click`'s config overrides.

                    - `defer_loading: optional boolean or null`

                      Defer loading for this member. Must resolve to the same value on every enabled member of the toolset.

                    - `enabled: optional boolean or null`

                      Whether this member is offered to the model. Default is per member, per the toolset's documentation. A member whose enabled resolves false is withheld from the served schema.

                  - `left_click_drag: optional BetaComputerLeftClickDragConfig or null`

                    `left_click_drag`'s config overrides.

                    - `defer_loading: optional boolean or null`

                      Defer loading for this member. Must resolve to the same value on every enabled member of the toolset.

                    - `enabled: optional boolean or null`

                      Whether this member is offered to the model. Default is per member, per the toolset's documentation. A member whose enabled resolves false is withheld from the served schema.

                  - `left_mouse_down: optional BetaComputerLeftMouseDownConfig or null`

                    `left_mouse_down`'s config overrides.

                    - `defer_loading: optional boolean or null`

                      Defer loading for this member. Must resolve to the same value on every enabled member of the toolset.

                    - `enabled: optional boolean or null`

                      Whether this member is offered to the model. Default is per member, per the toolset's documentation. A member whose enabled resolves false is withheld from the served schema.

                  - `left_mouse_up: optional BetaComputerLeftMouseUpConfig or null`

                    `left_mouse_up`'s config overrides.

                    - `defer_loading: optional boolean or null`

                      Defer loading for this member. Must resolve to the same value on every enabled member of the toolset.

                    - `enabled: optional boolean or null`

                      Whether this member is offered to the model. Default is per member, per the toolset's documentation. A member whose enabled resolves false is withheld from the served schema.

                  - `middle_click: optional BetaComputerMiddleClickConfig or null`

                    `middle_click`'s config overrides.

                    - `defer_loading: optional boolean or null`

                      Defer loading for this member. Must resolve to the same value on every enabled member of the toolset.

                    - `enabled: optional boolean or null`

                      Whether this member is offered to the model. Default is per member, per the toolset's documentation. A member whose enabled resolves false is withheld from the served schema.

                  - `mouse_move: optional BetaComputerMouseMoveConfig or null`

                    `mouse_move`'s config overrides.

                    - `defer_loading: optional boolean or null`

                      Defer loading for this member. Must resolve to the same value on every enabled member of the toolset.

                    - `enabled: optional boolean or null`

                      Whether this member is offered to the model. Default is per member, per the toolset's documentation. A member whose enabled resolves false is withheld from the served schema.

                  - `right_click: optional BetaComputerRightClickConfig or null`

                    `right_click`'s config overrides.

                    - `defer_loading: optional boolean or null`

                      Defer loading for this member. Must resolve to the same value on every enabled member of the toolset.

                    - `enabled: optional boolean or null`

                      Whether this member is offered to the model. Default is per member, per the toolset's documentation. A member whose enabled resolves false is withheld from the served schema.

                  - `screenshot: optional BetaComputerScreenshotConfig or null`

                    `screenshot`'s config overrides.

                    - `defer_loading: optional boolean or null`

                      Defer loading for this member. Must resolve to the same value on every enabled member of the toolset.

                    - `enabled: optional boolean or null`

                      Whether this member is offered to the model. Default is per member, per the toolset's documentation. A member whose enabled resolves false is withheld from the served schema.

                  - `scroll: optional BetaComputerScrollConfig or null`

                    `scroll`'s config overrides.

                    - `defer_loading: optional boolean or null`

                      Defer loading for this member. Must resolve to the same value on every enabled member of the toolset.

                    - `enabled: optional boolean or null`

                      Whether this member is offered to the model. Default is per member, per the toolset's documentation. A member whose enabled resolves false is withheld from the served schema.

                  - `triple_click: optional BetaComputerTripleClickConfig or null`

                    `triple_click`'s config overrides.

                    - `defer_loading: optional boolean or null`

                      Defer loading for this member. Must resolve to the same value on every enabled member of the toolset.

                    - `enabled: optional boolean or null`

                      Whether this member is offered to the model. Default is per member, per the toolset's documentation. A member whose enabled resolves false is withheld from the served schema.

                  - `wait: optional BetaComputerWaitConfig or null`

                    `wait`'s config overrides.

                    - `defer_loading: optional boolean or null`

                      Defer loading for this member. Must resolve to the same value on every enabled member of the toolset.

                    - `enabled: optional boolean or null`

                      Whether this member is offered to the model. Default is per member, per the toolset's documentation. A member whose enabled resolves false is withheld from the served schema.

                  - `zoom: optional BetaComputerZoomConfig or null`

                    `zoom`'s config overrides.

                    - `defer_loading: optional boolean or null`

                      Defer loading for this member. Must resolve to the same value on every enabled member of the toolset.

                    - `enabled: optional boolean or null`

                      Whether this member is offered to the model. Default is per member, per the toolset's documentation. A member whose enabled resolves false is withheld from the served schema.

              - `BetaToolTextEditor20250124 object`

                - `type: "text_editor_20250124"`

                - `name: "str_replace_editor"`

                  Name of the tool.

                  This is how the tool will be called by the model and in `tool_use` blocks.

                - `allowed_callers: optional array of "direct" or "code_execution_20250825" or "code_execution_20260120" or "code_execution_20260521"`

                  - `"direct"`

                  - `"code_execution_20250825"`

                  - `"code_execution_20260120"`

                  - `"code_execution_20260521"`

                - `cache_control: optional BetaCacheControlEphemeral or null`

                  Create a cache control breakpoint at this content block.

                - `defer_loading: optional boolean`

                  If true, tool will not be included in initial system prompt. Only loaded when returned via tool_reference from tool search.

                - `input_examples: optional array of map[unknown]`

                - `strict: optional boolean`

                  When true, guarantees schema validation on tool names and inputs

              - `BetaToolTextEditor20250429 object`

                - `type: "text_editor_20250429"`

                - `name: "str_replace_based_edit_tool"`

                  Name of the tool.

                  This is how the tool will be called by the model and in `tool_use` blocks.

                - `allowed_callers: optional array of "direct" or "code_execution_20250825" or "code_execution_20260120" or "code_execution_20260521"`

                  - `"direct"`

                  - `"code_execution_20250825"`

                  - `"code_execution_20260120"`

                  - `"code_execution_20260521"`

                - `cache_control: optional BetaCacheControlEphemeral or null`

                  Create a cache control breakpoint at this content block.

                - `defer_loading: optional boolean`

                  If true, tool will not be included in initial system prompt. Only loaded when returned via tool_reference from tool search.

                - `input_examples: optional array of map[unknown]`

                - `strict: optional boolean`

                  When true, guarantees schema validation on tool names and inputs

              - `BetaToolTextEditor20250728 object`

                - `type: "text_editor_20250728"`

                - `name: "str_replace_based_edit_tool"`

                  Name of the tool.

                  This is how the tool will be called by the model and in `tool_use` blocks.

                - `allowed_callers: optional array of "direct" or "code_execution_20250825" or "code_execution_20260120" or "code_execution_20260521"`

                  - `"direct"`

                  - `"code_execution_20250825"`

                  - `"code_execution_20260120"`

                  - `"code_execution_20260521"`

                - `cache_control: optional BetaCacheControlEphemeral or null`

                  Create a cache control breakpoint at this content block.

                - `defer_loading: optional boolean`

                  If true, tool will not be included in initial system prompt. Only loaded when returned via tool_reference from tool search.

                - `input_examples: optional array of map[unknown]`

                - `max_characters: optional number or null`

                  Maximum number of characters to display when viewing a file. If not specified, defaults to displaying the full file.

                  minimum: 1

                - `strict: optional boolean`

                  When true, guarantees schema validation on tool names and inputs

              - `BetaWebSearchTool20250305 object`

                - `type: "web_search_20250305"`

                - `name: "web_search"`

                  Name of the tool.

                  This is how the tool will be called by the model and in `tool_use` blocks.

                - `allowed_callers: optional array of "direct" or "code_execution_20250825" or "code_execution_20260120" or "code_execution_20260521"`

                  - `"direct"`

                  - `"code_execution_20250825"`

                  - `"code_execution_20260120"`

                  - `"code_execution_20260521"`

                - `allowed_domains: optional array of string or null`

                  If provided, only these domains will be included in results. Cannot be used alongside `blocked_domains`.

                - `blocked_domains: optional array of string or null`

                  If provided, these domains will never appear in results. Cannot be used alongside `allowed_domains`.

                - `cache_control: optional BetaCacheControlEphemeral or null`

                  Create a cache control breakpoint at this content block.

                - `defer_loading: optional boolean`

                  If true, tool will not be included in initial system prompt. Only loaded when returned via tool_reference from tool search.

                - `max_uses: optional number or null`

                  Maximum number of times the tool can be used in the API request.

                  minimum: 1

                - `strict: optional boolean`

                  When true, guarantees schema validation on tool names and inputs

                - `user_location: optional BetaUserLocation or null`

                  Parameters for the user's location. Used to provide more relevant search results.

                  - `type: "approximate"`

                  - `city: optional string or null`

                    The city of the user.

                    minLength: 1, maxLength: 255

                  - `country: optional string or null`

                    The two letter [ISO country code](https://en.wikipedia.org/wiki/ISO_3166-1_alpha-2) of the user.

                    minLength: 2, maxLength: 2

                  - `region: optional string or null`

                    The region of the user.

                    minLength: 1, maxLength: 255

                  - `timezone: optional string or null`

                    The [IANA timezone](https://nodatime.org/TimeZones) of the user.

                    minLength: 1, maxLength: 255

              - `BetaWebFetchTool20250910 object`

                - `type: "web_fetch_20250910"`

                - `name: "web_fetch"`

                  Name of the tool.

                  This is how the tool will be called by the model and in `tool_use` blocks.

                - `allowed_callers: optional array of "direct" or "code_execution_20250825" or "code_execution_20260120" or "code_execution_20260521"`

                  - `"direct"`

                  - `"code_execution_20250825"`

                  - `"code_execution_20260120"`

                  - `"code_execution_20260521"`

                - `allowed_domains: optional array of string or null`

                  List of domains to allow fetching from

                - `blocked_domains: optional array of string or null`

                  List of domains to block fetching from

                - `cache_control: optional BetaCacheControlEphemeral or null`

                  Create a cache control breakpoint at this content block.

                - `citations: optional BetaCitationsConfigParam or null`

                  Citations configuration for fetched documents. Citations are disabled by default.

                  - `enabled: optional boolean`

                - `defer_loading: optional boolean`

                  If true, tool will not be included in initial system prompt. Only loaded when returned via tool_reference from tool search.

                - `max_content_tokens: optional number or null`

                  Maximum number of tokens used by including web page text content in the context. The limit is approximate and does not apply to binary content such as PDFs.

                  minimum: 1

                - `max_uses: optional number or null`

                  Maximum number of times the tool can be used in the API request.

                  minimum: 1

                - `strict: optional boolean`

                  When true, guarantees schema validation on tool names and inputs

                - `url_sources: optional BetaWebFetchURLSources or null`

                  Which sources contribute to the set of URLs the tool may fetch. Omitted means every source.

                  - `client_tool_results: optional BetaWebFetchURLSourceAll or BetaWebFetchURLSourceNone or BetaWebFetchURLSourceOnly or BetaWebFetchURLSourceExcept`

                    Which client tools' results contribute fetchable URLs: "all", "none", or an only or except list of client tool names from tools[].

                    - `BetaWebFetchURLSourceAll object`

                      The `url_sources` variant under which a source contributes in
                      full: every result of the tool filter's source, or all user input.

                      - `type: "all"`

                    - `BetaWebFetchURLSourceNone object`

                      The `url_sources` variant under which a source contributes nothing:
                      no result of the tool filter's source, or no user input.

                      - `type: "none"`

                    - `BetaWebFetchURLSourceOnly object`

                      The tool filter variant under which only the named tools' results
                      contribute.

                      - `type: "only"`

                      - `tools: array of BetaWebFetchURLSourceToolReference`

                        - `type: "tool_reference"`

                        - `name: string`

                    - `BetaWebFetchURLSourceExcept object`

                      The tool filter variant under which every result but the named
                      tools' contributes.

                      - `type: "except"`

                      - `tools: array of BetaWebFetchURLSourceToolReference`

                        - `type: "tool_reference"`

                        - `name: string`

                  - `server_tool_results: optional BetaWebFetchURLSourceAll or BetaWebFetchURLSourceNone or BetaWebFetchURLSourceOnly or BetaWebFetchURLSourceExcept`

                    Which server tools' results contribute fetchable URLs: "all", "none", or an only or except list of server tool names from tools[]; only web_search and web_fetch results ever contribute.

                    - `BetaWebFetchURLSourceAll object`

                      The `url_sources` variant under which a source contributes in
                      full: every result of the tool filter's source, or all user input.

                    - `BetaWebFetchURLSourceNone object`

                      The `url_sources` variant under which a source contributes nothing:
                      no result of the tool filter's source, or no user input.

                    - `BetaWebFetchURLSourceOnly object`

                      The tool filter variant under which only the named tools' results
                      contribute.

                    - `BetaWebFetchURLSourceExcept object`

                      The tool filter variant under which every result but the named
                      tools' contributes.

                  - `user_input: optional BetaWebFetchURLSourceAll or BetaWebFetchURLSourceNone`

                    Whether URLs in user messages are fetchable: "all" or "none".

                    - `BetaWebFetchURLSourceAll object`

                      The `url_sources` variant under which a source contributes in
                      full: every result of the tool filter's source, or all user input.

                    - `BetaWebFetchURLSourceNone object`

                      The `url_sources` variant under which a source contributes nothing:
                      no result of the tool filter's source, or no user input.

              - `BetaWebSearchTool20260209 object`

                - `type: "web_search_20260209"`

                - `name: "web_search"`

                  Name of the tool.

                  This is how the tool will be called by the model and in `tool_use` blocks.

                - `allowed_callers: optional array of "direct" or "code_execution_20250825" or "code_execution_20260120" or "code_execution_20260521"`

                  - `"direct"`

                  - `"code_execution_20250825"`

                  - `"code_execution_20260120"`

                  - `"code_execution_20260521"`

                - `allowed_domains: optional array of string or null`

                  If provided, only these domains will be included in results. Cannot be used alongside `blocked_domains`.

                - `blocked_domains: optional array of string or null`

                  If provided, these domains will never appear in results. Cannot be used alongside `allowed_domains`.

                - `cache_control: optional BetaCacheControlEphemeral or null`

                  Create a cache control breakpoint at this content block.

                - `defer_loading: optional boolean`

                  If true, tool will not be included in initial system prompt. Only loaded when returned via tool_reference from tool search.

                - `max_uses: optional number or null`

                  Maximum number of times the tool can be used in the API request.

                  minimum: 1

                - `strict: optional boolean`

                  When true, guarantees schema validation on tool names and inputs

                - `user_location: optional BetaUserLocation or null`

                  Parameters for the user's location. Used to provide more relevant search results.

              - `BetaWebFetchTool20260209 object`

                - `type: "web_fetch_20260209"`

                - `name: "web_fetch"`

                  Name of the tool.

                  This is how the tool will be called by the model and in `tool_use` blocks.

                - `allowed_callers: optional array of "direct" or "code_execution_20250825" or "code_execution_20260120" or "code_execution_20260521"`

                  - `"direct"`

                  - `"code_execution_20250825"`

                  - `"code_execution_20260120"`

                  - `"code_execution_20260521"`

                - `allowed_domains: optional array of string or null`

                  List of domains to allow fetching from

                - `blocked_domains: optional array of string or null`

                  List of domains to block fetching from

                - `cache_control: optional BetaCacheControlEphemeral or null`

                  Create a cache control breakpoint at this content block.

                - `citations: optional BetaCitationsConfigParam or null`

                  Citations configuration for fetched documents. Citations are disabled by default.

                - `defer_loading: optional boolean`

                  If true, tool will not be included in initial system prompt. Only loaded when returned via tool_reference from tool search.

                - `max_content_tokens: optional number or null`

                  Maximum number of tokens used by including web page text content in the context. The limit is approximate and does not apply to binary content such as PDFs.

                  minimum: 1

                - `max_uses: optional number or null`

                  Maximum number of times the tool can be used in the API request.

                  minimum: 1

                - `strict: optional boolean`

                  When true, guarantees schema validation on tool names and inputs

                - `url_sources: optional BetaWebFetchURLSources or null`

                  Which sources contribute to the set of URLs the tool may fetch. Omitted means every source.

              - `BetaWebFetchTool20260309 object`

                Web fetch tool with use_cache parameter for bypassing cached content.

                - `type: "web_fetch_20260309"`

                - `name: "web_fetch"`

                  Name of the tool.

                  This is how the tool will be called by the model and in `tool_use` blocks.

                - `allowed_callers: optional array of "direct" or "code_execution_20250825" or "code_execution_20260120" or "code_execution_20260521"`

                  - `"direct"`

                  - `"code_execution_20250825"`

                  - `"code_execution_20260120"`

                  - `"code_execution_20260521"`

                - `allowed_domains: optional array of string or null`

                  List of domains to allow fetching from

                - `blocked_domains: optional array of string or null`

                  List of domains to block fetching from

                - `cache_control: optional BetaCacheControlEphemeral or null`

                  Create a cache control breakpoint at this content block.

                - `citations: optional BetaCitationsConfigParam or null`

                  Citations configuration for fetched documents. Citations are disabled by default.

                - `defer_loading: optional boolean`

                  If true, tool will not be included in initial system prompt. Only loaded when returned via tool_reference from tool search.

                - `max_content_tokens: optional number or null`

                  Maximum number of tokens used by including web page text content in the context. The limit is approximate and does not apply to binary content such as PDFs.

                  minimum: 1

                - `max_uses: optional number or null`

                  Maximum number of times the tool can be used in the API request.

                  minimum: 1

                - `strict: optional boolean`

                  When true, guarantees schema validation on tool names and inputs

                - `url_sources: optional BetaWebFetchURLSources or null`

                  Which sources contribute to the set of URLs the tool may fetch. Omitted means every source.

                - `use_cache: optional boolean`

                  Whether to use cached content. Set to false to bypass the cache and fetch fresh content. Only set to false when the user explicitly requests fresh content or when fetching rapidly-changing sources.

              - `BetaWebSearchTool20260318 object`

                - `type: "web_search_20260318"`

                - `name: "web_search"`

                  Name of the tool.

                  This is how the tool will be called by the model and in `tool_use` blocks.

                - `allowed_callers: optional array of "direct" or "code_execution_20250825" or "code_execution_20260120" or "code_execution_20260521"`

                  - `"direct"`

                  - `"code_execution_20250825"`

                  - `"code_execution_20260120"`

                  - `"code_execution_20260521"`

                - `allowed_domains: optional array of string or null`

                  If provided, only these domains will be included in results. Cannot be used alongside `blocked_domains`.

                - `blocked_domains: optional array of string or null`

                  If provided, these domains will never appear in results. Cannot be used alongside `allowed_domains`.

                - `cache_control: optional BetaCacheControlEphemeral or null`

                  Create a cache control breakpoint at this content block.

                - `defer_loading: optional boolean`

                  If true, tool will not be included in initial system prompt. Only loaded when returned via tool_reference from tool search.

                - `max_uses: optional number or null`

                  Maximum number of times the tool can be used in the API request.

                  minimum: 1

                - `response_inclusion: optional "full" or "excluded"`

                  How this tool's result blocks appear in the API response when the result was consumed by a completed code_execution call in the same turn. 'full' returns the complete content (default). 'excluded' drops the nested server_tool_use and result block pair entirely. Results from direct calls, or from code_execution calls that paused before completing, are always returned in full so they can be sent back on the next turn.

                  - `"full"`

                  - `"excluded"`

                - `strict: optional boolean`

                  When true, guarantees schema validation on tool names and inputs

                - `user_location: optional BetaUserLocation or null`

                  Parameters for the user's location. Used to provide more relevant search results.

              - `BetaWebFetchTool20260318 object`

                - `type: "web_fetch_20260318"`

                - `name: "web_fetch"`

                  Name of the tool.

                  This is how the tool will be called by the model and in `tool_use` blocks.

                - `allowed_callers: optional array of "direct" or "code_execution_20250825" or "code_execution_20260120" or "code_execution_20260521"`

                  - `"direct"`

                  - `"code_execution_20250825"`

                  - `"code_execution_20260120"`

                  - `"code_execution_20260521"`

                - `allowed_domains: optional array of string or null`

                  List of domains to allow fetching from

                - `blocked_domains: optional array of string or null`

                  List of domains to block fetching from

                - `cache_control: optional BetaCacheControlEphemeral or null`

                  Create a cache control breakpoint at this content block.

                - `citations: optional BetaCitationsConfigParam or null`

                  Citations configuration for fetched documents. Citations are disabled by default.

                - `defer_loading: optional boolean`

                  If true, tool will not be included in initial system prompt. Only loaded when returned via tool_reference from tool search.

                - `max_content_tokens: optional number or null`

                  Maximum number of tokens used by including web page text content in the context. The limit is approximate and does not apply to binary content such as PDFs.

                  minimum: 1

                - `max_uses: optional number or null`

                  Maximum number of times the tool can be used in the API request.

                  minimum: 1

                - `response_inclusion: optional "full" or "excluded"`

                  How this tool's result blocks appear in the API response when the result was consumed by a completed code_execution call in the same turn. 'full' returns the complete content (default). 'excluded' drops the nested server_tool_use and result block pair entirely. Results from direct calls, or from code_execution calls that paused before completing, are always returned in full so they can be sent back on the next turn.

                  - `"full"`

                  - `"excluded"`

                - `strict: optional boolean`

                  When true, guarantees schema validation on tool names and inputs

                - `url_sources: optional BetaWebFetchURLSources or null`

                  Which sources contribute to the set of URLs the tool may fetch. Omitted means every source.

                - `use_cache: optional boolean`

                  Whether to use cached content. Set to false to bypass the cache and fetch fresh content. Only set to false when the user explicitly requests fresh content or when fetching rapidly-changing sources.

              - `BetaAdvisorTool20260301 object`

                - `type: "advisor_20260301"`

                - `model: Model`

                  The model that will complete your prompt.

                  See [models](https://docs.anthropic.com/en/docs/models-overview) for additional details and options.

                  - `"claude-opus-5-6"`

                    Powerful intelligence for coding, knowledge work, and long-running agents

                  - `"claude-sonnet-5-6"`

                    Efficient model for coding and agents

                  - `"claude-fable-5-2"`

                    Built for the most ambitious work in coding, enterprise workflows, and the sciences

                  - `"claude-mythos-5-2"`

                    Built for the most demanding cybersecurity and life sciences research, available through verification programs

                  - `"claude-haiku-5-5"`

                    Fastest model for high-volume, real-time tasks

                  - `"claude-sonnet-5-5"`

                    Efficient model for coding and agents

                  - `"claude-fable-5-1"`

                    Frontier intelligence for ambitious tasks across coding, scientific discovery, and enterprise workflows

                  - `"claude-opus-5-5"`

                    Powerful intelligence for coding, knowledge work, and long-running agents

                  - `"claude-mythos-5-1"`

                    Our most capable model for cybersecurity and biology research, available through trusted access programs

                  - `"claude-sonnet-5"`

                    Efficient model for coding and agents

                  - `"claude-fable-5"`

                    Next generation of intelligence for the hardest knowledge work and coding problems

                  - `"claude-mythos-5"`

                    Most capable model for cybersecurity and biology research

                  - `"claude-opus-5"`

                    Powerful intelligence for long-running agents and coding

                  - `"claude-opus-4-8"`

                    Powerful intelligence for long-running agents and coding

                  - `"claude-opus-4-7"`

                    Powerful intelligence for long-running agents and coding

                  - `"claude-opus-4-6"`

                    Powerful intelligence for long-running agents and coding

                  - `"claude-sonnet-4-6"`

                    Best combination of speed and intelligence

                  - `"claude-haiku-4-5"`

                  - `"claude-haiku-4-5-20251001"`

                  - `"claude-opus-4-5"`

                    **Deprecated**: Will reach end-of-life on January 22, 2027. Please migrate to claude-opus-5-5. Visit https://docs.anthropic.com/en/docs/resources/model-deprecations for more information.

                    Powerful intelligence for long-running agents and coding

                  - `"claude-opus-4-5-20251101"`

                    **Deprecated**: Will reach end-of-life on January 22, 2027. Please migrate to claude-opus-5-5. Visit https://docs.anthropic.com/en/docs/resources/model-deprecations for more information.

                    Powerful intelligence for long-running agents and coding

                  - `string`

                - `name: "advisor"`

                  Name of the tool.

                  This is how the tool will be called by the model and in `tool_use` blocks.

                - `allowed_callers: optional array of "direct" or "code_execution_20250825" or "code_execution_20260120" or "code_execution_20260521"`

                  - `"direct"`

                  - `"code_execution_20250825"`

                  - `"code_execution_20260120"`

                  - `"code_execution_20260521"`

                - `cache_control: optional BetaCacheControlEphemeral or null`

                  Create a cache control breakpoint at this content block.

                - `caching: optional BetaCacheControlEphemeral or null`

                  Caching for the advisor's own prompt. When set, each advisor call writes a cache entry at the given TTL so subsequent calls in the same conversation read the stable prefix. When omitted, the advisor prompt is not cached.

                - `defer_loading: optional boolean`

                  If true, tool will not be included in initial system prompt. Only loaded when returned via tool_reference from tool search.

                - `max_tokens: optional number or null`

                  Bounds the advisor's total output (thinking + text) per call. When the advisor hits this cap, the returned advisor_result or advisor_redacted_result block carries stop_reason='max_tokens', and a truncation note is appended to the advice text the worker model sees (inside the encrypted blob in redacted mode). When set, the API also passes the advisor its remaining-token budget, so the advisor shapes its output toward the cap. When omitted, the advisor model's default output cap applies and the API doesn't pass a budget.

                  minimum: 1024

                - `max_uses: optional number or null`

                  Maximum number of times the tool can be used in the API request.

                  minimum: 1

                - `strict: optional boolean`

                  When true, guarantees schema validation on tool names and inputs

              - `BetaToolSearchToolBM25_20251119 object`

                - `type: "tool_search_tool_bm25_20251119" or "tool_search_tool_bm25"`

                  - `"tool_search_tool_bm25_20251119"`

                  - `"tool_search_tool_bm25"`

                - `name: "tool_search_tool_bm25"`

                  Name of the tool.

                  This is how the tool will be called by the model and in `tool_use` blocks.

                - `allowed_callers: optional array of "direct" or "code_execution_20250825" or "code_execution_20260120" or "code_execution_20260521"`

                  - `"direct"`

                  - `"code_execution_20250825"`

                  - `"code_execution_20260120"`

                  - `"code_execution_20260521"`

                - `cache_control: optional BetaCacheControlEphemeral or null`

                  Create a cache control breakpoint at this content block.

                - `defer_loading: optional boolean`

                  If true, tool will not be included in initial system prompt. Only loaded when returned via tool_reference from tool search.

                - `strict: optional boolean`

                  When true, guarantees schema validation on tool names and inputs

              - `BetaToolSearchToolRegex20251119 object`

                - `type: "tool_search_tool_regex_20251119" or "tool_search_tool_regex"`

                  - `"tool_search_tool_regex_20251119"`

                  - `"tool_search_tool_regex"`

                - `name: "tool_search_tool_regex"`

                  Name of the tool.

                  This is how the tool will be called by the model and in `tool_use` blocks.

                - `allowed_callers: optional array of "direct" or "code_execution_20250825" or "code_execution_20260120" or "code_execution_20260521"`

                  - `"direct"`

                  - `"code_execution_20250825"`

                  - `"code_execution_20260120"`

                  - `"code_execution_20260521"`

                - `cache_control: optional BetaCacheControlEphemeral or null`

                  Create a cache control breakpoint at this content block.

                - `defer_loading: optional boolean`

                  If true, tool will not be included in initial system prompt. Only loaded when returned via tool_reference from tool search.

                - `strict: optional boolean`

                  When true, guarantees schema validation on tool names and inputs

              - `BetaMCPToolset object`

                Configuration for a group of tools from an MCP server.

                Allows configuring enabled status and defer_loading for all tools
                from an MCP server, with optional per-tool overrides.

                - `type: "mcp_toolset"`

                - `mcp_server_name: string`

                  Name of the MCP server to configure tools for

                  minLength: 1, maxLength: 255

                - `cache_control: optional BetaCacheControlEphemeral or null`

                  Create a cache control breakpoint at this content block.

                - `configs: optional map[BetaMCPToolConfig] or null`

                  Configuration overrides for specific tools, keyed by tool name

                  - `defer_loading: optional boolean`

                  - `enabled: optional boolean`

                - `default_config: optional BetaMCPToolDefaultConfig`

                  Default configuration applied to all tools from this server

                  - `defer_loading: optional boolean`

                  - `enabled: optional boolean`

                - `tools: optional array of BetaMCPToolParam or null`

                  The server's tool listing, pinned: when present, the server is not asked for its tools before sampling and exactly these entries, with `default_config` and `configs` applied, are the toolset's tools. Copy it from the `mcp_tool_listing` block of an earlier response.

                  - `input_schema: map[unknown]`

                    The tool's input schema as the MCP server lists it, verbatim.

                  - `name: string`

                    The tool's name as the MCP server lists it (not prefixed with the server name).

                    minLength: 1

                  - `description: optional string or null`

                    The tool's description as the MCP server lists it.

              - `BetaWaitTool20261101 object`

                The tool that the model calls when it has nothing to do until a running
                tool call has a result.

                Declare it from the first request of a conversation, so that `tools` does not
                change midway. A request must declare it once `messages` holds a `tool_result`
                whose `status` is `running`, or a later result for the same call.

                The API does not wait. After a `wait` call, send your next request when a
                result is ready, or when any `timeout_seconds` in the `wait` call's input or
                your `max_wait_seconds` has passed. In that request, answer the `wait` call
                with a `tool_result` of its own, and send each ready result as a `tool_result`
                with the `tool_use_id` of the call that it belongs to.

                - `type: "wait_20261101"`

                - `name: "wait"`

                  Name of the tool.

                  This is how the tool will be called by the model and in `tool_use` blocks.

                - `cache_control: optional BetaCacheControlEphemeral or null`

                  Create a cache control breakpoint at this content block.

                - `max_wait_seconds: optional number`

                  The longest that one wait may last, in seconds. The model is told this limit. The API does not enforce it, so your code must end the wait.

                  minimum: 1, maximum: 86400

      - `BetaResponseToolRemovalBlock object`

        An entry of a `compaction` block's `tool_changes`: a tool of the
        request's `tools` (or an MCP tool or toolset) that the compacted range
        withdrew. Send it back unchanged.

        - `type: "tool_removal"`

          default: tool_removal

        - `tool: BetaResponseToolChangeToolReference or BetaResponseToolChangeMCPToolReference or BetaResponseToolChangeMCPToolsetReference`

          A reference to the withdrawn `tools` entry, MCP tool or MCP toolset.

          - `BetaResponseToolChangeToolReference object`

            Reference to a single tool, by the name the model uses to call it, as
            a `compaction` block's `tool_changes` entry reports it: a tool
            declared in `tools` or defined by an earlier `tool_addition` block.
            Send it back unchanged with the block.

          - `BetaResponseToolChangeMCPToolReference object`

            Reference to a single MCP tool, by its server and its name on that
            server, as a `compaction` block's `tool_changes` entry reports it.
            Send it back unchanged with the block.

          - `BetaResponseToolChangeMCPToolsetReference object`

            Reference to every tool in the named MCP server's toolset, as a
            `compaction` block's `tool_changes` entry reports it. Send it back
            unchanged with the block.

  - `BetaFallbackBlock object`

    Marks the point in `content` where one model's output gives way to the next.

    One block appears per hop where a preceding model actually ran this turn and
    declined. A turn where no preceding model ran and declined has no such
    boundary and carries no block — the signal for whether a fallback model
    served the response is the presence of a `fallback_message` entry in
    `usage.iterations`, not this block.

    The block is treated like a server-tool content block for streaming: it
    arrives via the standard `content_block_start` / `content_block_stop`
    pair and carries no deltas.

    - `type: "fallback"`

      default: fallback

    - `from: BetaFallbackInfo`

      The model whose output ends at this point — the model that declined at this hop. When the declining hop is the requested model, its `model` echoes the top-level `model` string the caller sent (alias or canonical); when the declining hop is a fallback model, its `model` is that model's canonical id.

      - `model: Model`

        The model that will complete your prompt.

        See [models](https://docs.anthropic.com/en/docs/models-overview) for additional details and options.

    - `to: BetaFallbackInfo`

      The fallback model producing the content that follows this block. Its `model` is always the canonical id.

    - `trigger: BetaFallbackRefusalTrigger`

      What caused the `from` model to hand over at this hop.

      - `type: "refusal"`

        default: refusal

      - `category: "cyber" or "bio" or "frontier_llm" or 3 more or null`

        The policy category that triggered the `from` model's refusal at this hop. `null` when the refusal doesn't map to a named category. Same vocabulary as `stop_details.category`.

        - `"cyber"`

          The request could enable cyber harm, such as malware or exploit development. Benign cybersecurity work can also trigger this category.

        - `"bio"`

          The request could enable biological harm, such as dangerous lab methods. Beneficial life sciences work can also trigger this category.

        - `"frontier_llm"`

          The request may involve work that could speed up frontier AI development. Adjacent AI research work can also trigger this category.

        - `"reasoning_extraction"`

          The request asks the model to reproduce its internal reasoning in the response text. To get reasoning in a structured form instead, use [adaptive thinking](https://platform.claude.com/docs/en/build-with-claude/adaptive-thinking?sdk=http).

        - `"general_harms"`

          The request could be related to an area that was determined as harmful. Benign work might sometimes trigger this category.

        - `"cryptanalysis"`

          The request could help with research aimed at breaking widely used cryptography deployed in real-world systems, including legacy or deprecated schemes, or at solving the math problems that this cryptography relies on. Benign math and cybersecurity work can also trigger this category.

  - `BetaMCPToolListingBlock object`

    The tool listing the server fetched from an MCP server while producing
    this response. Send the assistant message back unchanged, this block
    included, so later requests use this listing instead of asking the MCP
    server again.

    - `type: "mcp_tool_listing"`

      default: mcp_tool_listing

    - `mcp_server_name: string`

    - `tools: array of BetaMCPTool`

      - `input_schema: map[unknown]`

      - `name: string`

      - `description: optional string`

### Beta Content Block Param

- `BetaContentBlockParam = BetaTextBlockParam or BetaImageBlockParam or BetaRequestDocumentBlock or 21 more`

  - `BetaTextBlockParam object`

    - `type: "text"`

    - `text: string`

      minLength: 1

    - `cache_control: optional BetaCacheControlEphemeral or null`

      Create a cache control breakpoint at this content block.

      - `type: "ephemeral"`

      - `ttl: optional "5m" or "1h"`

        The time-to-live for the cache control breakpoint.

        This may be one the following values:

        - `5m`: 5 minutes
        - `1h`: 1 hour

        Defaults to `5m`. See [prompt caching pricing](https://platform.claude.com/docs/en/build-with-claude/prompt-caching?sdk=http) for details.

        - `"5m"`

        - `"1h"`

    - `citations: optional array of BetaTextCitationParam or null`

      - `BetaCitationCharLocationParam object`

        - `type: "char_location"`

        - `cited_text: string`

        - `document_index: number`

          minimum: 0

        - `document_title: string or null`

          minLength: 1, maxLength: 500

        - `end_char_index: number`

        - `start_char_index: number`

          minimum: 0

      - `BetaCitationPageLocationParam object`

        - `type: "page_location"`

        - `cited_text: string`

        - `document_index: number`

          minimum: 0

        - `document_title: string or null`

          minLength: 1, maxLength: 500

        - `end_page_number: number`

        - `start_page_number: number`

          minimum: 1

      - `BetaCitationContentBlockLocationParam object`

        - `type: "content_block_location"`

        - `cited_text: string`

          The full text of the cited block range, concatenated.

          Always equals the contents of `content[start_block_index:end_block_index]` joined together. The text block is the minimal citable unit; this field is never a substring of a single block. Not counted toward output tokens, and not counted toward input tokens when sent back in subsequent turns.

        - `document_index: number`

          minimum: 0

        - `document_title: string or null`

          minLength: 1, maxLength: 500

        - `end_block_index: number`

          Exclusive 0-based end index of the cited block range in the source's `content` array.

          Always greater than `start_block_index`; a single-block citation has `end_block_index = start_block_index + 1`.

        - `start_block_index: number`

          0-based index of the first cited block in the source's `content` array.

          minimum: 0

      - `BetaCitationWebSearchResultLocationParam object`

        - `type: "web_search_result_location"`

        - `cited_text: string`

        - `encrypted_index: string`

        - `title: string or null`

          minLength: 1, maxLength: 512

        - `url: string`

          minLength: 1

      - `BetaCitationSearchResultLocationParam object`

        - `type: "search_result_location"`

        - `cited_text: string`

          The full text of the cited block range, concatenated.

          Always equals the contents of `content[start_block_index:end_block_index]` joined together. The text block is the minimal citable unit; this field is never a substring of a single block. Not counted toward output tokens, and not counted toward input tokens when sent back in subsequent turns.

        - `end_block_index: number`

          Exclusive 0-based end index of the cited block range in the source's `content` array.

          Always greater than `start_block_index`; a single-block citation has `end_block_index = start_block_index + 1`.

        - `search_result_index: number`

          0-based index of the cited search result among all `search_result` content blocks in the request, in the order they appear across messages and tool results.

          Counted separately from `document_index`; server-side web search results are not included in this count.

          minimum: 0

        - `source: string`

        - `start_block_index: number`

          0-based index of the first cited block in the source's `content` array.

          minimum: 0

        - `title: string or null`

  - `BetaImageBlockParam object`

    - `type: "image"`

    - `source: BetaBase64ImageSource or BetaURLImageSource or BetaFileImageSource`

      - `BetaBase64ImageSource object`

        - `type: "base64"`

        - `data: string`

          format: byte

        - `media_type: "image/jpeg" or "image/png" or "image/gif" or "image/webp"`

          - `"image/jpeg"`

          - `"image/png"`

          - `"image/gif"`

          - `"image/webp"`

      - `BetaURLImageSource object`

        - `type: "url"`

        - `url: string`

      - `BetaFileImageSource object`

        - `type: "file"`

        - `file_id: string`

    - `cache_control: optional BetaCacheControlEphemeral or null`

      Create a cache control breakpoint at this content block.

    - `transformations: optional BetaImageTransformationsParam or null`

      Configures the transformations the server applies to this image before the model observes it. Each key names a condition the server transforms images for; its value selects the transformation applied. Omitted keys keep their default behavior, and an empty object is equivalent to omitting the field.

      - `oversized_image: optional "downsize" or "error"`

        What the server does when this image exceeds the model's maximum image size. `"downsize"` (the default) scales the image down to fit, which changes the dimensions the model observes without telling you. `"error"` instead rejects the request with a 400 error naming the image's dimensions and the largest dimensions that fit, so you can scale the image deliberately — your image is never silently scaled down.

        - `"downsize"`

        - `"error"`

  - `BetaRequestDocumentBlock object`

    - `type: "document"`

    - `source: BetaBase64PDFSource or BetaPlainTextSource or BetaContentBlockSource or 2 more`

      - `BetaBase64PDFSource object`

        - `type: "base64"`

        - `data: string`

          format: byte

        - `media_type: "application/pdf"`

      - `BetaPlainTextSource object`

        - `type: "text"`

        - `data: string`

        - `media_type: "text/plain"`

      - `BetaContentBlockSource object`

        - `type: "content"`

        - `content: string or array of BetaContentBlockSourceContent`

          - `string`

          - `BetaContentBlockSourceContent = array of BetaContentBlockSourceContent`

            - `BetaTextBlockParam object`

            - `BetaImageBlockParam object`

      - `BetaURLPDFSource object`

        - `type: "url"`

        - `url: string`

      - `BetaFileDocumentSource object`

        - `type: "file"`

        - `file_id: string`

    - `cache_control: optional BetaCacheControlEphemeral or null`

      Create a cache control breakpoint at this content block.

    - `citations: optional BetaCitationsConfigParam or null`

      - `enabled: optional boolean`

    - `context: optional string or null`

      minLength: 1

    - `title: optional string or null`

      minLength: 1, maxLength: 500

  - `BetaSearchResultBlockParam object`

    - `type: "search_result"`

    - `content: array of BetaTextBlockParam`

      - `type: "text"`

      - `text: string`

        minLength: 1

      - `cache_control: optional BetaCacheControlEphemeral or null`

        Create a cache control breakpoint at this content block.

      - `citations: optional array of BetaTextCitationParam or null`

    - `source: string`

    - `title: string`

    - `cache_control: optional BetaCacheControlEphemeral or null`

      Create a cache control breakpoint at this content block.

    - `citations: optional BetaCitationsConfigParam`

  - `BetaThinkingBlockParam object`

    - `type: "thinking"`

    - `signature: string`

      The `signature` value of this thinking block, exactly as returned by the API in a previous response. Used to verify that the block was generated by Claude.

      Thinking blocks must be passed back unmodified and in their original order; a modified block results in a 400 `invalid_request_error`.

    - `thinking: string`

      The `thinking` text of this block as returned by the API.

  - `BetaRedactedThinkingBlockParam object`

    - `type: "redacted_thinking"`

    - `data: string`

      The `data` value of this redacted thinking block, exactly as returned by the API in a previous response. Opaque and encrypted; pass it back unchanged.

  - `BetaToolUseBlockParam object`

    - `type: "tool_use"`

    - `id: string`

      pattern: ^[a-zA-Z0-9_-]+$

    - `input: map[unknown]`

    - `name: string`

      minLength: 1, maxLength: 200

    - `cache_control: optional BetaCacheControlEphemeral or null`

      Create a cache control breakpoint at this content block.

    - `caller: optional BetaDirectCaller or BetaServerToolCaller or BetaServerToolCaller20260120`

      - `BetaDirectCaller object`

        Tool invocation directly from the model.

        - `type: "direct"`

      - `BetaServerToolCaller object`

        Tool invocation generated by a server-side tool.

        - `type: "code_execution_20250825"`

        - `tool_id: string`

          pattern: ^srvtoolu_[a-zA-Z0-9_]+$

      - `BetaServerToolCaller20260120 object`

        - `type: "code_execution_20260120"`

        - `tool_id: string`

          pattern: ^srvtoolu_[a-zA-Z0-9_]+$

    - `toolset_name: optional string or null`

      For a toolset member tool_use, the toolset family this member belongs to.

      minLength: 1, maxLength: 64, pattern: ^[a-zA-Z0-9_-]+$

  - `BetaToolResultBlockParam object`

    - `type: "tool_result"`

    - `tool_use_id: string`

      pattern: ^[a-zA-Z0-9_-]+$

    - `cache_control: optional BetaCacheControlEphemeral or null`

      Create a cache control breakpoint at this content block.

    - `content: optional string or array of BetaTextBlockParam or BetaImageBlockParam or BetaSearchResultBlockParam or 3 more`

      - `string`

      - `array of BetaTextBlockParam or BetaImageBlockParam or BetaSearchResultBlockParam or 3 more`

        - `BetaTextBlockParam object`

        - `BetaImageBlockParam object`

        - `BetaSearchResultBlockParam object`

        - `BetaRequestDocumentBlock object`

        - `BetaToolReferenceBlockParam object`

          Tool reference block that can be included in tool_result content.

          - `type: "tool_reference"`

          - `tool_name: string`

            minLength: 1, maxLength: 256, pattern: ^[a-zA-Z0-9_-]{1,256}$

          - `cache_control: optional BetaCacheControlEphemeral or null`

            Create a cache control breakpoint at this content block.

        - `BetaBrowserStateBlockParam object`

          The caller's browser state after a browser toolset member call —
          the full inventory of open tabs, which tab is active, and any side
          effects (tabs opened, download state changes) the call produced.

          At most one per `tool_result`, only on a non-error result answering a
          browser toolset member `tool_use`. The server renders the
          model-visible text from it; the model never sees the raw fields.

          - `type: "browser_state"`

          - `tabs: array of BetaBrowserStateTabEntry`

            All tabs open in the browser after this call — the full inventory, not a delta. May be empty. Whenever non-empty, exactly one entry carries `active: true`.

            maxItems: 100

            - `tab_id: string`

              The caller-assigned identifier for this tab, unique within the inventory.

              minLength: 1, maxLength: 4096, pattern: ^[^\x00-\x1f\x7f-\x9f\u2028\u2029]*$

            - `title: string`

              The title of the page the tab is showing. May be empty.

              maxLength: 4096, pattern: ^[^\x00-\x1f\x7f-\x9f\u2028\u2029]*$

            - `url: string`

              The URL of the page the tab is showing. May be empty.

              maxLength: 4096, pattern: ^[^\x00-\x1f\x7f-\x9f\u2028\u2029]*$

            - `active: optional boolean`

              Whether this tab is the active tab after this call. Whenever `tabs` is non-empty, exactly one entry is marked `active: true`.

          - `cache_control: optional BetaCacheControlEphemeral or null`

            Create a cache control breakpoint at this content block.

          - `state_changes: optional array of BetaBrowserStateChange or null`

            Tabs opened and download state changes during this call. "Nothing to report" is expressed by omitting the field, never by an empty list.

            minItems: 1, maxItems: 200

            - `BetaBrowserStateChangeTabOpened object`

              A tab this call's execution opened that remains open at its end —
              the creation delta of the `tabs` inventory, not an event log.

              Carries only the `tab_id`; the tab's `title` and `url` live on its
              `tabs` entry, which must include the same `tab_id`. A tab opened
              during a failed call gets no deferred `tab_opened`; it simply appears
              in the next result's `tabs` inventory.

              - `type: "tab_opened"`

              - `tab_id: string`

                The `tab_id` of the opened tab, present in `tabs`.

                minLength: 1, maxLength: 4096, pattern: ^[^\x00-\x1f\x7f-\x9f\u2028\u2029]*$

            - `BetaBrowserStateChangeDownloadStarted object`

              A file download that started during this call.

              - `type: "download_started"`

              - `download_id: string`

                The caller-assigned identifier for this download, stable across the state changes reporting it.

                minLength: 1, maxLength: 4096, pattern: ^[^\x00-\x1f\x7f-\x9f\u2028\u2029]*$

              - `url: string`

                The final post-redirect URL the download was served from.

                maxLength: 4096, pattern: ^[^\x00-\x1f\x7f-\x9f\u2028\u2029]*$

            - `BetaBrowserStateChangeDownloadCompleted object`

              A file download that finished during this call, reported with the
              same `download_id` as its `download_started` — or without a prior
              `download_started`, when the download finished during the call that
              started it (at most one state change per `download_id` per result).

              - `type: "download_completed"`

              - `download_id: string`

                The caller-assigned identifier for this download, stable across the state changes reporting it.

                minLength: 1, maxLength: 4096, pattern: ^[^\x00-\x1f\x7f-\x9f\u2028\u2029]*$

              - `url: string`

                The final post-redirect URL the download was served from.

                maxLength: 4096, pattern: ^[^\x00-\x1f\x7f-\x9f\u2028\u2029]*$

              - `path: optional string or null`

                Where the executor saved the file, on the executor's filesystem. Only included when another tool in the same environment can read the file at that path.

                maxLength: 4096, pattern: ^[^\x00-\x1f\x7f-\x9f\u2028\u2029]*$

              - `size_bytes: optional number or null`

                The completed download's size.

                minimum: 0

            - `BetaBrowserStateChangeDownloadFailed object`

              A file download that failed — or was cancelled — during this call.

              - `type: "download_failed"`

              - `download_id: string`

                The caller-assigned identifier for this download, stable across the state changes reporting it.

                minLength: 1, maxLength: 4096, pattern: ^[^\x00-\x1f\x7f-\x9f\u2028\u2029]*$

              - `url: string`

                The final post-redirect URL the download was served from.

                maxLength: 4096, pattern: ^[^\x00-\x1f\x7f-\x9f\u2028\u2029]*$

              - `error: optional string or null`

                The failure or cancellation detail, when known.

                maxLength: 4096, pattern: ^[^\x00-\x1f\x7f-\x9f\u2028\u2029]*$

    - `is_error: optional boolean`

    - `status: optional "running" or "completed" or "failed"`

      The state of the tool call after this result. `running` keeps the call open, so that later `user` messages can send more results for it. `running` works only for a call to a custom tool that the request defines, and only when the model made that call directly, not from code execution. The request must then declare the `wait_20261101` tool. `completed` and `failed` end the call, and `failed` means the same as `is_error: true`. `status` and `is_error` cannot be sent together. Without `status`, the call ends as `failed` if `is_error` is true, and as `completed` otherwise.

      - `"running"`

      - `"completed"`

      - `"failed"`

    - `toolset_name: optional string or null`

      For a toolset member tool_result, the toolset family of the paired tool_use.

      minLength: 1, maxLength: 64, pattern: ^[a-zA-Z0-9_-]+$

  - `BetaServerToolUseBlockParam object`

    - `type: "server_tool_use"`

    - `id: string`

      pattern: ^srvtoolu_[a-zA-Z0-9_]+$

    - `input: map[unknown]`

    - `name: "advisor" or "web_search" or "web_fetch" or 5 more`

      - `"advisor"`

      - `"web_search"`

      - `"web_fetch"`

      - `"code_execution"`

      - `"bash_code_execution"`

      - `"text_editor_code_execution"`

      - `"tool_search_tool_regex"`

      - `"tool_search_tool_bm25"`

    - `cache_control: optional BetaCacheControlEphemeral or null`

      Create a cache control breakpoint at this content block.

    - `caller: optional BetaDirectCaller or BetaServerToolCaller or BetaServerToolCaller20260120`

      - `BetaDirectCaller object`

        Tool invocation directly from the model.

      - `BetaServerToolCaller object`

        Tool invocation generated by a server-side tool.

      - `BetaServerToolCaller20260120 object`

  - `BetaWebSearchToolResultBlockParam object`

    - `type: "web_search_tool_result"`

    - `content: BetaWebSearchToolResultBlockParamContent`

      - `ResultBlock = array of BetaWebSearchResultBlockParam`

        - `type: "web_search_result"`

        - `encrypted_content: string`

        - `title: string`

        - `url: string`

        - `page_age: optional string or null`

      - `BetaWebSearchToolRequestErrorObject object`

        - `type: "web_search_tool_result_error"`

        - `error_code: BetaWebSearchToolResultErrorCode`

          - `"invalid_tool_input"`

          - `"unavailable"`

          - `"max_uses_exceeded"`

          - `"too_many_requests"`

          - `"query_too_long"`

          - `"request_too_large"`

    - `tool_use_id: string`

      pattern: ^srvtoolu_[a-zA-Z0-9_]+$

    - `cache_control: optional BetaCacheControlEphemeral or null`

      Create a cache control breakpoint at this content block.

    - `caller: optional BetaDirectCaller or BetaServerToolCaller or BetaServerToolCaller20260120`

      - `BetaDirectCaller object`

        Tool invocation directly from the model.

      - `BetaServerToolCaller object`

        Tool invocation generated by a server-side tool.

      - `BetaServerToolCaller20260120 object`

  - `BetaWebFetchToolResultBlockParam object`

    - `type: "web_fetch_tool_result"`

    - `content: BetaWebFetchToolResultErrorBlockParam or BetaWebFetchBlockParam`

      - `BetaWebFetchToolResultErrorBlockParam object`

        - `type: "web_fetch_tool_result_error"`

        - `error_code: BetaWebFetchToolResultErrorCode`

          - `"invalid_tool_input"`

          - `"url_too_long"`

          - `"url_not_allowed"`

          - `"url_not_in_prior_context"`

          - `"url_not_accessible"`

          - `"unsupported_content_type"`

          - `"too_many_requests"`

          - `"max_uses_exceeded"`

          - `"unavailable"`

          - `"content_too_large"`

      - `BetaWebFetchBlockParam object`

        - `type: "web_fetch_result"`

        - `content: BetaRequestDocumentBlock`

        - `url: string`

          Fetched content URL

        - `retrieved_at: optional string or null`

          ISO 8601 timestamp when the content was retrieved

    - `tool_use_id: string`

      pattern: ^srvtoolu_[a-zA-Z0-9_]+$

    - `cache_control: optional BetaCacheControlEphemeral or null`

      Create a cache control breakpoint at this content block.

    - `caller: optional BetaDirectCaller or BetaServerToolCaller or BetaServerToolCaller20260120`

      - `BetaDirectCaller object`

        Tool invocation directly from the model.

      - `BetaServerToolCaller object`

        Tool invocation generated by a server-side tool.

      - `BetaServerToolCaller20260120 object`

  - `BetaAdvisorToolResultBlockParam object`

    - `type: "advisor_tool_result"`

    - `content: BetaAdvisorToolResultErrorParam or BetaAdvisorResultBlockParam or BetaAdvisorRedactedResultBlockParam`

      - `BetaAdvisorToolResultErrorParam object`

        - `type: "advisor_tool_result_error"`

        - `error_code: "max_uses_exceeded" or "prompt_too_long" or "too_many_requests" or 4 more`

          - `"max_uses_exceeded"`

          - `"prompt_too_long"`

          - `"too_many_requests"`

          - `"overloaded"`

          - `"unavailable"`

          - `"execution_time_exceeded"`

          - `"model_not_found"`

      - `BetaAdvisorResultBlockParam object`

        - `type: "advisor_result"`

        - `text: string`

        - `stop_reason: optional string or null`

      - `BetaAdvisorRedactedResultBlockParam object`

        - `type: "advisor_redacted_result"`

        - `encrypted_content: string`

          Opaque blob produced by a prior response; must be round-tripped verbatim.

        - `stop_reason: optional string or null`

    - `tool_use_id: string`

      pattern: ^srvtoolu_[a-zA-Z0-9_]+$

    - `cache_control: optional BetaCacheControlEphemeral or null`

      Create a cache control breakpoint at this content block.

  - `BetaCodeExecutionToolResultBlockParam object`

    - `type: "code_execution_tool_result"`

    - `content: BetaCodeExecutionToolResultBlockParamContent`

      - `BetaCodeExecutionToolResultErrorParam object`

        - `type: "code_execution_tool_result_error"`

        - `error_code: BetaCodeExecutionToolResultErrorCode`

          - `"invalid_tool_input"`

          - `"unavailable"`

          - `"too_many_requests"`

          - `"execution_time_exceeded"`

      - `BetaCodeExecutionResultBlockParam object`

        - `type: "code_execution_result"`

        - `content: array of BetaCodeExecutionOutputBlockParam`

          - `type: "code_execution_output"`

          - `file_id: string`

        - `return_code: number`

        - `stderr: string`

        - `stdout: string`

      - `BetaEncryptedCodeExecutionResultBlockParam object`

        The output and exit code of Python code that Claude ran with the code execution tool, with standard output in encrypted form, sent back in a later request.

        - `type: "encrypted_code_execution_result"`

        - `content: array of BetaCodeExecutionOutputBlockParam`

          - `type: "code_execution_output"`

          - `file_id: string`

        - `encrypted_stdout: string`

        - `return_code: number`

        - `stderr: string`

    - `tool_use_id: string`

      pattern: ^srvtoolu_[a-zA-Z0-9_]+$

    - `cache_control: optional BetaCacheControlEphemeral or null`

      Create a cache control breakpoint at this content block.

  - `BetaBashCodeExecutionToolResultBlockParam object`

    - `type: "bash_code_execution_tool_result"`

    - `content: BetaBashCodeExecutionToolResultErrorParam or BetaBashCodeExecutionResultBlockParam`

      - `BetaBashCodeExecutionToolResultErrorParam object`

        - `type: "bash_code_execution_tool_result_error"`

        - `error_code: "invalid_tool_input" or "unavailable" or "too_many_requests" or 2 more`

          - `"invalid_tool_input"`

          - `"unavailable"`

          - `"too_many_requests"`

          - `"execution_time_exceeded"`

          - `"output_file_too_large"`

      - `BetaBashCodeExecutionResultBlockParam object`

        - `type: "bash_code_execution_result"`

        - `content: array of BetaBashCodeExecutionOutputBlockParam`

          - `type: "bash_code_execution_output"`

          - `file_id: string`

        - `return_code: number`

        - `stderr: string`

        - `stdout: string`

    - `tool_use_id: string`

      pattern: ^srvtoolu_[a-zA-Z0-9_]+$

    - `cache_control: optional BetaCacheControlEphemeral or null`

      Create a cache control breakpoint at this content block.

  - `BetaTextEditorCodeExecutionToolResultBlockParam object`

    - `type: "text_editor_code_execution_tool_result"`

    - `content: BetaTextEditorCodeExecutionToolResultErrorParam or BetaTextEditorCodeExecutionViewResultBlockParam or BetaTextEditorCodeExecutionCreateResultBlockParam or BetaTextEditorCodeExecutionStrReplaceResultBlockParam`

      - `BetaTextEditorCodeExecutionToolResultErrorParam object`

        - `type: "text_editor_code_execution_tool_result_error"`

        - `error_code: "invalid_tool_input" or "unavailable" or "too_many_requests" or 2 more`

          - `"invalid_tool_input"`

          - `"unavailable"`

          - `"too_many_requests"`

          - `"execution_time_exceeded"`

          - `"file_not_found"`

        - `error_message: optional string or null`

      - `BetaTextEditorCodeExecutionViewResultBlockParam object`

        - `type: "text_editor_code_execution_view_result"`

        - `content: string`

        - `file_type: "text" or "image" or "pdf"`

          - `"text"`

          - `"image"`

          - `"pdf"`

        - `num_lines: optional number or null`

        - `start_line: optional number or null`

        - `total_lines: optional number or null`

      - `BetaTextEditorCodeExecutionCreateResultBlockParam object`

        - `type: "text_editor_code_execution_create_result"`

        - `is_file_update: boolean`

      - `BetaTextEditorCodeExecutionStrReplaceResultBlockParam object`

        - `type: "text_editor_code_execution_str_replace_result"`

        - `lines: optional array of string or null`

        - `new_lines: optional number or null`

        - `new_start: optional number or null`

        - `old_lines: optional number or null`

        - `old_start: optional number or null`

    - `tool_use_id: string`

      pattern: ^srvtoolu_[a-zA-Z0-9_]+$

    - `cache_control: optional BetaCacheControlEphemeral or null`

      Create a cache control breakpoint at this content block.

  - `BetaToolSearchToolResultBlockParam object`

    - `type: "tool_search_tool_result"`

    - `content: BetaToolSearchToolResultErrorParam or BetaToolSearchToolSearchResultBlockParam`

      - `BetaToolSearchToolResultErrorParam object`

        - `type: "tool_search_tool_result_error"`

        - `error_code: "invalid_tool_input" or "unavailable" or "too_many_requests" or "execution_time_exceeded"`

          - `"invalid_tool_input"`

          - `"unavailable"`

          - `"too_many_requests"`

          - `"execution_time_exceeded"`

        - `error_message: optional string or null`

      - `BetaToolSearchToolSearchResultBlockParam object`

        - `type: "tool_search_tool_search_result"`

        - `tool_references: array of BetaToolReferenceBlockParam`

          - `type: "tool_reference"`

          - `tool_name: string`

            minLength: 1, maxLength: 256, pattern: ^[a-zA-Z0-9_-]{1,256}$

          - `cache_control: optional BetaCacheControlEphemeral or null`

            Create a cache control breakpoint at this content block.

    - `tool_use_id: string`

      pattern: ^srvtoolu_[a-zA-Z0-9_]+$

    - `cache_control: optional BetaCacheControlEphemeral or null`

      Create a cache control breakpoint at this content block.

  - `BetaMCPToolUseBlockParam object`

    - `type: "mcp_tool_use"`

    - `id: string`

      pattern: ^[a-zA-Z0-9_-]+$

    - `input: map[unknown]`

    - `name: string`

    - `server_name: string`

      The name of the MCP server

    - `cache_control: optional BetaCacheControlEphemeral or null`

      Create a cache control breakpoint at this content block.

  - `BetaRequestMCPToolResultBlockParam object`

    - `type: "mcp_tool_result"`

    - `tool_use_id: string`

      pattern: ^[a-zA-Z0-9_-]+$

    - `cache_control: optional BetaCacheControlEphemeral or null`

      Create a cache control breakpoint at this content block.

    - `content: optional string or array of BetaMCPToolResultContentParam`

      - `string`

      - `BetaMCPToolResultBlockParamContent = array of BetaMCPToolResultContentParam`

        - `BetaTextBlockParam object`

        - `BetaMCPToolResultImageBlockParam object`

          An image from an MCP tool's result, sent back from an earlier response.

          - `type: "image"`

          - `source: BetaBase64ImageSource`

            The image's media type and base64 data.

            - `BetaBase64ImageSource object`

          - `transformations: optional BetaImageTransformationsParam or null`

            Configures the transformations the server applies to this image before the model observes it.

    - `is_error: optional boolean`

  - `BetaContainerUploadBlockParam object`

    A content block that represents a file to be uploaded to the container
    Files uploaded via this block will be available in the container's input directory.

    - `type: "container_upload"`

    - `file_id: string`

    - `cache_control: optional BetaCacheControlEphemeral or null`

      Create a cache control breakpoint at this content block.

  - `BetaCompactionBlockParam object`

    A compaction block containing summary of previous context.

    Users should round-trip these blocks from responses to subsequent requests
    to maintain context across compaction boundaries.

    When content is None, the block represents a failed compaction. The server
    treats these as no-ops. Empty string content is not allowed.

    - `type: "compaction"`

    - `cache_control: optional BetaCacheControlEphemeral or null`

      Create a cache control breakpoint at this content block.

    - `content: optional string or null`

      Summary of previously compacted content, or null if compaction failed

    - `encrypted_content: optional string or null`

      Opaque metadata from prior compaction, to be round-tripped verbatim

    - `signature: optional string or null`

      The block's signature as returned, to be sent back verbatim

    - `tool_changes: optional array of BetaRequestToolAdditionBlock or BetaRequestToolRemovalBlock or null`

      The tool changes of the compacted range, as the server returned them on this block: the `tool_addition` and `tool_removal` entries that take the request's `tools` to the tool set in effect at the end of the range. Send them back unchanged with the block.

      - `BetaRequestToolAdditionBlock object`

        Mid-conversation directive to make a tool available.

        `tool` is a reference to a tool (or MCP toolset) declared in the
        request's `tools`. Under the `inline-tools-2026-09-15` beta it may
        instead be a reference to a tool defined earlier in `messages`, or a
        `tool_definition` object that carries an inline tool definition in
        `definition` (the same object a `tools` entry holds). An `mcp_toolset`
        definition also requires `mcp-client-2026-09-15` or a later MCP beta. The tool is
        offered to the model from this point in the conversation onward.

        - `type: "tool_addition"`

        - `tool: BetaToolChangeToolReference or BetaToolChangeMCPToolReference or BetaToolChangeMCPToolsetReference or BetaToolChangeToolDefinitionParam`

          - `BetaToolChangeToolReference object`

            Reference to a single tool, by the name the model uses to call it: a
            tool declared in `tools` or defined by an earlier `tool_addition`
            block. Does not accept the composed `{server}_{name}` form the server
            assigns to MCP-resolved tools; use `mcp_tool_reference` or
            `mcp_toolset_reference` for those.

            - `type: "tool_reference"`

            - `name: string`

              pattern: ^[a-zA-Z0-9_-]{1,128}$

          - `BetaToolChangeMCPToolReference object`

            Reference to a single MCP tool by its server and remote name; the
            same `server_name`/`name` pair `mcp_tool_use` carries.

            - `type: "mcp_tool_reference"`

            - `name: string`

            - `server_name: string`

          - `BetaToolChangeMCPToolsetReference object`

            Reference to every tool in the named MCP server's toolset.

            - `type: "mcp_toolset_reference"`

            - `server_name: string`

          - `BetaToolChangeToolDefinitionParam object`

            A tool defined by value: `definition` is a `tools` entry (any kind
            `tools` accepts, an MCP toolset included). An `mcp_toolset` given here
            also requires `mcp-client-2026-09-15` or a later MCP beta.

            - `type: "tool_definition"`

            - `definition: BetaToolUnion`

              - `BetaTool object`

                - `type: optional "custom" or null`

                - `input_schema: object`

                  [JSON schema](https://json-schema.org/draft/2020-12) for this tool's input.

                  This defines the shape of the `input` that your tool accepts and that the model will produce.

                  - `type: "object"`

                  - `properties: optional map[unknown] or null`

                  - `required: optional array of string or null`

                - `name: string`

                  Name of the tool.

                  This is how the tool will be called by the model and in `tool_use` blocks.

                  minLength: 1, maxLength: 128, pattern: ^[a-zA-Z0-9_-]{1,128}$

                - `allowed_callers: optional array of "direct" or "code_execution_20250825" or "code_execution_20260120" or "code_execution_20260521"`

                  - `"direct"`

                  - `"code_execution_20250825"`

                  - `"code_execution_20260120"`

                  - `"code_execution_20260521"`

                - `cache_control: optional BetaCacheControlEphemeral or null`

                  Create a cache control breakpoint at this content block.

                - `defer_loading: optional boolean`

                  If true, tool will not be included in initial system prompt. Only loaded when returned via tool_reference from tool search.

                - `description: optional string`

                  Description of what this tool does.

                  Tool descriptions should be as detailed as possible. The more information that the model has about what the tool is and how to use it, the better it will perform. You can use natural language descriptions to reinforce important aspects of the tool input JSON schema.

                - `eager_input_streaming: optional boolean or null`

                  Enable eager input streaming for this tool. When true, tool input parameters will be streamed incrementally as they are generated, and types will be inferred on-the-fly rather than buffering the full JSON output. When false, streaming is disabled for this tool even if the fine-grained-tool-streaming beta is active. When null (default), uses the default behavior based on beta headers.

                - `input_examples: optional array of map[unknown]`

                - `strict: optional boolean`

                  When true, guarantees schema validation on tool names and inputs

              - `BetaToolBash20241022 object`

                - `type: "bash_20241022"`

                - `name: "bash"`

                  Name of the tool.

                  This is how the tool will be called by the model and in `tool_use` blocks.

                - `allowed_callers: optional array of "direct" or "code_execution_20250825" or "code_execution_20260120" or "code_execution_20260521"`

                  - `"direct"`

                  - `"code_execution_20250825"`

                  - `"code_execution_20260120"`

                  - `"code_execution_20260521"`

                - `cache_control: optional BetaCacheControlEphemeral or null`

                  Create a cache control breakpoint at this content block.

                - `defer_loading: optional boolean`

                  If true, tool will not be included in initial system prompt. Only loaded when returned via tool_reference from tool search.

                - `input_examples: optional array of map[unknown]`

                - `strict: optional boolean`

                  When true, guarantees schema validation on tool names and inputs

              - `BetaToolBash20250124 object`

                - `type: "bash_20250124"`

                - `name: "bash"`

                  Name of the tool.

                  This is how the tool will be called by the model and in `tool_use` blocks.

                - `allowed_callers: optional array of "direct" or "code_execution_20250825" or "code_execution_20260120" or "code_execution_20260521"`

                  - `"direct"`

                  - `"code_execution_20250825"`

                  - `"code_execution_20260120"`

                  - `"code_execution_20260521"`

                - `cache_control: optional BetaCacheControlEphemeral or null`

                  Create a cache control breakpoint at this content block.

                - `defer_loading: optional boolean`

                  If true, tool will not be included in initial system prompt. Only loaded when returned via tool_reference from tool search.

                - `input_examples: optional array of map[unknown]`

                - `strict: optional boolean`

                  When true, guarantees schema validation on tool names and inputs

              - `BetaCodeExecutionTool20250522 object`

                - `type: "code_execution_20250522"`

                - `name: "code_execution"`

                  Name of the tool.

                  This is how the tool will be called by the model and in `tool_use` blocks.

                - `allowed_callers: optional array of "direct" or "code_execution_20250825" or "code_execution_20260120" or "code_execution_20260521"`

                  - `"direct"`

                  - `"code_execution_20250825"`

                  - `"code_execution_20260120"`

                  - `"code_execution_20260521"`

                - `cache_control: optional BetaCacheControlEphemeral or null`

                  Create a cache control breakpoint at this content block.

                - `defer_loading: optional boolean`

                  If true, tool will not be included in initial system prompt. Only loaded when returned via tool_reference from tool search.

                - `strict: optional boolean`

                  When true, guarantees schema validation on tool names and inputs

              - `BetaCodeExecutionTool20250825 object`

                - `type: "code_execution_20250825"`

                - `name: "code_execution"`

                  Name of the tool.

                  This is how the tool will be called by the model and in `tool_use` blocks.

                - `allowed_callers: optional array of "direct" or "code_execution_20250825" or "code_execution_20260120" or "code_execution_20260521"`

                  - `"direct"`

                  - `"code_execution_20250825"`

                  - `"code_execution_20260120"`

                  - `"code_execution_20260521"`

                - `cache_control: optional BetaCacheControlEphemeral or null`

                  Create a cache control breakpoint at this content block.

                - `defer_loading: optional boolean`

                  If true, tool will not be included in initial system prompt. Only loaded when returned via tool_reference from tool search.

                - `strict: optional boolean`

                  When true, guarantees schema validation on tool names and inputs

              - `BetaCodeExecutionTool20260120 object`

                A `tools` entry for the code execution tool, version `code_execution_20260120`. It adds REPL state persistence to version `code_execution_20250825`.

                REPL state persistence applies with programmatic tool calling. With it, the Python interpreter state, such as variable bindings, persists across requests that reuse the container.

                See the [code execution tool guide](https://platform.claude.com/docs/en/agents-and-tools/tool-use/code-execution-tool?sdk=http#tool-versions) to learn what each tool version adds.

                - `type: "code_execution_20260120"`

                - `name: "code_execution"`

                  Name of the tool.

                  This is how the tool will be called by the model and in `tool_use` blocks.

                - `allowed_callers: optional array of "direct" or "code_execution_20250825" or "code_execution_20260120" or "code_execution_20260521"`

                  - `"direct"`

                  - `"code_execution_20250825"`

                  - `"code_execution_20260120"`

                  - `"code_execution_20260521"`

                - `cache_control: optional BetaCacheControlEphemeral or null`

                  Create a cache control breakpoint at this content block.

                - `defer_loading: optional boolean`

                  If true, tool will not be included in initial system prompt. Only loaded when returned via tool_reference from tool search.

                - `strict: optional boolean`

                  When true, guarantees schema validation on tool names and inputs

              - `BetaCodeExecutionTool20260521 object`

                Code execution tool with REPL state persistence.

                - `type: "code_execution_20260521"`

                - `name: "code_execution"`

                  Name of the tool.

                  This is how the tool will be called by the model and in `tool_use` blocks.

                - `allowed_callers: optional array of "direct" or "code_execution_20250825" or "code_execution_20260120" or "code_execution_20260521"`

                  - `"direct"`

                  - `"code_execution_20250825"`

                  - `"code_execution_20260120"`

                  - `"code_execution_20260521"`

                - `cache_control: optional BetaCacheControlEphemeral or null`

                  Create a cache control breakpoint at this content block.

                - `defer_loading: optional boolean`

                  If true, tool will not be included in initial system prompt. Only loaded when returned via tool_reference from tool search.

                - `strict: optional boolean`

                  When true, guarantees schema validation on tool names and inputs

              - `BetaBrowserToolset20260801 object`

                The browser toolset: a single `tools[]` entry (carrying no
                `name`) that declares the browser tool family. The model is served
                the family's tool with any members disabled via `configs` removed
                from its schema.

                - `type: "browser_toolset_20260801"`

                - `cache_control: optional BetaCacheControlEphemeral or null`

                  Create a cache control breakpoint at this content block.

                - `configs: optional BetaBrowserToolsetConfigs or null`

                  Sparse per-member overrides, keyed by member name. Absent, null, and {} are equivalent; a member's defaults apply wherever its key is absent.

                  - `type: optional BetaBrowserTypeConfig or null`

                    `type`'s config overrides.

                    - `defer_loading: optional boolean or null`

                      Defer loading for this member. Must resolve to the same value on every enabled member of the toolset.

                    - `enabled: optional boolean or null`

                      Whether this member is offered to the model. Default is per member, per the toolset's documentation. A member whose enabled resolves false is withheld from the served schema.

                  - `close_tab: optional BetaBrowserCloseTabConfig or null`

                    `close_tab`'s config overrides.

                    - `defer_loading: optional boolean or null`

                      Defer loading for this member. Must resolve to the same value on every enabled member of the toolset.

                    - `enabled: optional boolean or null`

                      Whether this member is offered to the model. Default is per member, per the toolset's documentation. A member whose enabled resolves false is withheld from the served schema.

                  - `double_click: optional BetaBrowserDoubleClickConfig or null`

                    `double_click`'s config overrides.

                    - `defer_loading: optional boolean or null`

                      Defer loading for this member. Must resolve to the same value on every enabled member of the toolset.

                    - `enabled: optional boolean or null`

                      Whether this member is offered to the model. Default is per member, per the toolset's documentation. A member whose enabled resolves false is withheld from the served schema.

                  - `file_upload: optional BetaBrowserFileUploadConfig or null`

                    `file_upload`'s config overrides.

                    - `defer_loading: optional boolean or null`

                      Defer loading for this member. Must resolve to the same value on every enabled member of the toolset.

                    - `enabled: optional boolean or null`

                      Whether this member is offered to the model. Default is per member, per the toolset's documentation. A member whose enabled resolves false is withheld from the served schema.

                  - `find: optional BetaBrowserFindConfig or null`

                    `find`'s config overrides.

                    - `defer_loading: optional boolean or null`

                      Defer loading for this member. Must resolve to the same value on every enabled member of the toolset.

                    - `enabled: optional boolean or null`

                      Whether this member is offered to the model. Default is per member, per the toolset's documentation. A member whose enabled resolves false is withheld from the served schema.

                  - `form_input: optional BetaBrowserFormInputConfig or null`

                    `form_input`'s config overrides.

                    - `defer_loading: optional boolean or null`

                      Defer loading for this member. Must resolve to the same value on every enabled member of the toolset.

                    - `enabled: optional boolean or null`

                      Whether this member is offered to the model. Default is per member, per the toolset's documentation. A member whose enabled resolves false is withheld from the served schema.

                  - `get_page_text: optional BetaBrowserGetPageTextConfig or null`

                    `get_page_text`'s config overrides.

                    - `defer_loading: optional boolean or null`

                      Defer loading for this member. Must resolve to the same value on every enabled member of the toolset.

                    - `enabled: optional boolean or null`

                      Whether this member is offered to the model. Default is per member, per the toolset's documentation. A member whose enabled resolves false is withheld from the served schema.

                  - `hold_key: optional BetaBrowserHoldKeyConfig or null`

                    `hold_key`'s config overrides.

                    - `defer_loading: optional boolean or null`

                      Defer loading for this member. Must resolve to the same value on every enabled member of the toolset.

                    - `enabled: optional boolean or null`

                      Whether this member is offered to the model. Default is per member, per the toolset's documentation. A member whose enabled resolves false is withheld from the served schema.

                  - `hover: optional BetaBrowserHoverConfig or null`

                    `hover`'s config overrides.

                    - `defer_loading: optional boolean or null`

                      Defer loading for this member. Must resolve to the same value on every enabled member of the toolset.

                    - `enabled: optional boolean or null`

                      Whether this member is offered to the model. Default is per member, per the toolset's documentation. A member whose enabled resolves false is withheld from the served schema.

                  - `javascript_exec: optional BetaBrowserJavaScriptExecConfig or null`

                    `javascript_exec`'s config overrides.

                    - `defer_loading: optional boolean or null`

                      Defer loading for this member. Must resolve to the same value on every enabled member of the toolset.

                    - `enabled: optional boolean or null`

                      Whether this member is offered to the model. Default is per member, per the toolset's documentation. A member whose enabled resolves false is withheld from the served schema.

                  - `key: optional BetaBrowserKeyConfig or null`

                    `key`'s config overrides.

                    - `defer_loading: optional boolean or null`

                      Defer loading for this member. Must resolve to the same value on every enabled member of the toolset.

                    - `enabled: optional boolean or null`

                      Whether this member is offered to the model. Default is per member, per the toolset's documentation. A member whose enabled resolves false is withheld from the served schema.

                  - `left_click: optional BetaBrowserLeftClickConfig or null`

                    `left_click`'s config overrides.

                    - `defer_loading: optional boolean or null`

                      Defer loading for this member. Must resolve to the same value on every enabled member of the toolset.

                    - `enabled: optional boolean or null`

                      Whether this member is offered to the model. Default is per member, per the toolset's documentation. A member whose enabled resolves false is withheld from the served schema.

                  - `left_click_drag: optional BetaBrowserLeftClickDragConfig or null`

                    `left_click_drag`'s config overrides.

                    - `defer_loading: optional boolean or null`

                      Defer loading for this member. Must resolve to the same value on every enabled member of the toolset.

                    - `enabled: optional boolean or null`

                      Whether this member is offered to the model. Default is per member, per the toolset's documentation. A member whose enabled resolves false is withheld from the served schema.

                  - `left_mouse_down: optional BetaBrowserLeftMouseDownConfig or null`

                    `left_mouse_down`'s config overrides.

                    - `defer_loading: optional boolean or null`

                      Defer loading for this member. Must resolve to the same value on every enabled member of the toolset.

                    - `enabled: optional boolean or null`

                      Whether this member is offered to the model. Default is per member, per the toolset's documentation. A member whose enabled resolves false is withheld from the served schema.

                  - `left_mouse_up: optional BetaBrowserLeftMouseUpConfig or null`

                    `left_mouse_up`'s config overrides.

                    - `defer_loading: optional boolean or null`

                      Defer loading for this member. Must resolve to the same value on every enabled member of the toolset.

                    - `enabled: optional boolean or null`

                      Whether this member is offered to the model. Default is per member, per the toolset's documentation. A member whose enabled resolves false is withheld from the served schema.

                  - `list_tabs: optional BetaBrowserListTabsConfig or null`

                    `list_tabs`'s config overrides.

                    - `defer_loading: optional boolean or null`

                      Defer loading for this member. Must resolve to the same value on every enabled member of the toolset.

                    - `enabled: optional boolean or null`

                      Whether this member is offered to the model. Default is per member, per the toolset's documentation. A member whose enabled resolves false is withheld from the served schema.

                  - `middle_click: optional BetaBrowserMiddleClickConfig or null`

                    `middle_click`'s config overrides.

                    - `defer_loading: optional boolean or null`

                      Defer loading for this member. Must resolve to the same value on every enabled member of the toolset.

                    - `enabled: optional boolean or null`

                      Whether this member is offered to the model. Default is per member, per the toolset's documentation. A member whose enabled resolves false is withheld from the served schema.

                  - `mouse_move: optional BetaBrowserMouseMoveConfig or null`

                    `mouse_move`'s config overrides.

                    - `defer_loading: optional boolean or null`

                      Defer loading for this member. Must resolve to the same value on every enabled member of the toolset.

                    - `enabled: optional boolean or null`

                      Whether this member is offered to the model. Default is per member, per the toolset's documentation. A member whose enabled resolves false is withheld from the served schema.

                  - `navigate: optional BetaBrowserNavigateConfig or null`

                    `navigate`'s config overrides.

                    - `defer_loading: optional boolean or null`

                      Defer loading for this member. Must resolve to the same value on every enabled member of the toolset.

                    - `enabled: optional boolean or null`

                      Whether this member is offered to the model. Default is per member, per the toolset's documentation. A member whose enabled resolves false is withheld from the served schema.

                  - `new_tab: optional BetaBrowserNewTabConfig or null`

                    `new_tab`'s config overrides.

                    - `defer_loading: optional boolean or null`

                      Defer loading for this member. Must resolve to the same value on every enabled member of the toolset.

                    - `enabled: optional boolean or null`

                      Whether this member is offered to the model. Default is per member, per the toolset's documentation. A member whose enabled resolves false is withheld from the served schema.

                  - `read_console: optional BetaBrowserReadConsoleConfig or null`

                    `read_console`'s config overrides.

                    - `defer_loading: optional boolean or null`

                      Defer loading for this member. Must resolve to the same value on every enabled member of the toolset.

                    - `enabled: optional boolean or null`

                      Whether this member is offered to the model. Default is per member, per the toolset's documentation. A member whose enabled resolves false is withheld from the served schema.

                  - `read_network: optional BetaBrowserReadNetworkConfig or null`

                    `read_network`'s config overrides.

                    - `defer_loading: optional boolean or null`

                      Defer loading for this member. Must resolve to the same value on every enabled member of the toolset.

                    - `enabled: optional boolean or null`

                      Whether this member is offered to the model. Default is per member, per the toolset's documentation. A member whose enabled resolves false is withheld from the served schema.

                  - `read_page: optional BetaBrowserReadPageConfig or null`

                    `read_page`'s config overrides.

                    - `defer_loading: optional boolean or null`

                      Defer loading for this member. Must resolve to the same value on every enabled member of the toolset.

                    - `enabled: optional boolean or null`

                      Whether this member is offered to the model. Default is per member, per the toolset's documentation. A member whose enabled resolves false is withheld from the served schema.

                  - `right_click: optional BetaBrowserRightClickConfig or null`

                    `right_click`'s config overrides.

                    - `defer_loading: optional boolean or null`

                      Defer loading for this member. Must resolve to the same value on every enabled member of the toolset.

                    - `enabled: optional boolean or null`

                      Whether this member is offered to the model. Default is per member, per the toolset's documentation. A member whose enabled resolves false is withheld from the served schema.

                  - `screenshot: optional BetaBrowserScreenshotConfig or null`

                    `screenshot`'s config overrides.

                    - `defer_loading: optional boolean or null`

                      Defer loading for this member. Must resolve to the same value on every enabled member of the toolset.

                    - `enabled: optional boolean or null`

                      Whether this member is offered to the model. Default is per member, per the toolset's documentation. A member whose enabled resolves false is withheld from the served schema.

                  - `scroll: optional BetaBrowserScrollConfig or null`

                    `scroll`'s config overrides.

                    - `defer_loading: optional boolean or null`

                      Defer loading for this member. Must resolve to the same value on every enabled member of the toolset.

                    - `enabled: optional boolean or null`

                      Whether this member is offered to the model. Default is per member, per the toolset's documentation. A member whose enabled resolves false is withheld from the served schema.

                  - `scroll_to: optional BetaBrowserScrollToConfig or null`

                    `scroll_to`'s config overrides.

                    - `defer_loading: optional boolean or null`

                      Defer loading for this member. Must resolve to the same value on every enabled member of the toolset.

                    - `enabled: optional boolean or null`

                      Whether this member is offered to the model. Default is per member, per the toolset's documentation. A member whose enabled resolves false is withheld from the served schema.

                  - `switch_tab: optional BetaBrowserSwitchTabConfig or null`

                    `switch_tab`'s config overrides.

                    - `defer_loading: optional boolean or null`

                      Defer loading for this member. Must resolve to the same value on every enabled member of the toolset.

                    - `enabled: optional boolean or null`

                      Whether this member is offered to the model. Default is per member, per the toolset's documentation. A member whose enabled resolves false is withheld from the served schema.

                  - `triple_click: optional BetaBrowserTripleClickConfig or null`

                    `triple_click`'s config overrides.

                    - `defer_loading: optional boolean or null`

                      Defer loading for this member. Must resolve to the same value on every enabled member of the toolset.

                    - `enabled: optional boolean or null`

                      Whether this member is offered to the model. Default is per member, per the toolset's documentation. A member whose enabled resolves false is withheld from the served schema.

                  - `wait: optional BetaBrowserWaitConfig or null`

                    `wait`'s config overrides.

                    - `defer_loading: optional boolean or null`

                      Defer loading for this member. Must resolve to the same value on every enabled member of the toolset.

                    - `enabled: optional boolean or null`

                      Whether this member is offered to the model. Default is per member, per the toolset's documentation. A member whose enabled resolves false is withheld from the served schema.

                  - `zoom: optional BetaBrowserZoomConfig or null`

                    `zoom`'s config overrides.

                    - `defer_loading: optional boolean or null`

                      Defer loading for this member. Must resolve to the same value on every enabled member of the toolset.

                    - `enabled: optional boolean or null`

                      Whether this member is offered to the model. Default is per member, per the toolset's documentation. A member whose enabled resolves false is withheld from the served schema.

              - `BetaToolComputerUse20241022 object`

                - `type: "computer_20241022"`

                - `display_height_px: number`

                  The height of the display in pixels.

                  minimum: 1

                - `display_width_px: number`

                  The width of the display in pixels.

                  minimum: 1

                - `name: "computer"`

                  Name of the tool.

                  This is how the tool will be called by the model and in `tool_use` blocks.

                - `allowed_callers: optional array of "direct" or "code_execution_20250825" or "code_execution_20260120" or "code_execution_20260521"`

                  - `"direct"`

                  - `"code_execution_20250825"`

                  - `"code_execution_20260120"`

                  - `"code_execution_20260521"`

                - `cache_control: optional BetaCacheControlEphemeral or null`

                  Create a cache control breakpoint at this content block.

                - `defer_loading: optional boolean`

                  If true, tool will not be included in initial system prompt. Only loaded when returned via tool_reference from tool search.

                - `display_number: optional number or null`

                  The X11 display number (e.g. 0, 1) for the display.

                  minimum: 0

                - `input_examples: optional array of map[unknown]`

                - `strict: optional boolean`

                  When true, guarantees schema validation on tool names and inputs

              - `BetaMemoryTool20250818 object`

                - `type: "memory_20250818"`

                - `name: "memory"`

                  Name of the tool.

                  This is how the tool will be called by the model and in `tool_use` blocks.

                - `allowed_callers: optional array of "direct" or "code_execution_20250825" or "code_execution_20260120" or "code_execution_20260521"`

                  - `"direct"`

                  - `"code_execution_20250825"`

                  - `"code_execution_20260120"`

                  - `"code_execution_20260521"`

                - `cache_control: optional BetaCacheControlEphemeral or null`

                  Create a cache control breakpoint at this content block.

                - `defer_loading: optional boolean`

                  If true, tool will not be included in initial system prompt. Only loaded when returned via tool_reference from tool search.

                - `input_examples: optional array of map[unknown]`

                - `strict: optional boolean`

                  When true, guarantees schema validation on tool names and inputs

              - `BetaToolComputerUse20250124 object`

                - `type: "computer_20250124"`

                - `display_height_px: number`

                  The height of the display in pixels.

                  minimum: 1

                - `display_width_px: number`

                  The width of the display in pixels.

                  minimum: 1

                - `name: "computer"`

                  Name of the tool.

                  This is how the tool will be called by the model and in `tool_use` blocks.

                - `allowed_callers: optional array of "direct" or "code_execution_20250825" or "code_execution_20260120" or "code_execution_20260521"`

                  - `"direct"`

                  - `"code_execution_20250825"`

                  - `"code_execution_20260120"`

                  - `"code_execution_20260521"`

                - `cache_control: optional BetaCacheControlEphemeral or null`

                  Create a cache control breakpoint at this content block.

                - `defer_loading: optional boolean`

                  If true, tool will not be included in initial system prompt. Only loaded when returned via tool_reference from tool search.

                - `display_number: optional number or null`

                  The X11 display number (e.g. 0, 1) for the display.

                  minimum: 0

                - `input_examples: optional array of map[unknown]`

                - `strict: optional boolean`

                  When true, guarantees schema validation on tool names and inputs

              - `BetaToolTextEditor20241022 object`

                - `type: "text_editor_20241022"`

                - `name: "str_replace_editor"`

                  Name of the tool.

                  This is how the tool will be called by the model and in `tool_use` blocks.

                - `allowed_callers: optional array of "direct" or "code_execution_20250825" or "code_execution_20260120" or "code_execution_20260521"`

                  - `"direct"`

                  - `"code_execution_20250825"`

                  - `"code_execution_20260120"`

                  - `"code_execution_20260521"`

                - `cache_control: optional BetaCacheControlEphemeral or null`

                  Create a cache control breakpoint at this content block.

                - `defer_loading: optional boolean`

                  If true, tool will not be included in initial system prompt. Only loaded when returned via tool_reference from tool search.

                - `input_examples: optional array of map[unknown]`

                - `strict: optional boolean`

                  When true, guarantees schema validation on tool names and inputs

              - `BetaToolComputerUse20251124 object`

                - `type: "computer_20251124"`

                - `display_height_px: number`

                  The height of the display in pixels.

                  minimum: 1

                - `display_width_px: number`

                  The width of the display in pixels.

                  minimum: 1

                - `name: "computer"`

                  Name of the tool.

                  This is how the tool will be called by the model and in `tool_use` blocks.

                - `allowed_callers: optional array of "direct" or "code_execution_20250825" or "code_execution_20260120" or "code_execution_20260521"`

                  - `"direct"`

                  - `"code_execution_20250825"`

                  - `"code_execution_20260120"`

                  - `"code_execution_20260521"`

                - `cache_control: optional BetaCacheControlEphemeral or null`

                  Create a cache control breakpoint at this content block.

                - `defer_loading: optional boolean`

                  If true, tool will not be included in initial system prompt. Only loaded when returned via tool_reference from tool search.

                - `display_number: optional number or null`

                  The X11 display number (e.g. 0, 1) for the display.

                  minimum: 0

                - `enable_zoom: optional boolean`

                  Whether to enable an action to take a zoomed-in screenshot of the screen.

                - `input_examples: optional array of map[unknown]`

                - `strict: optional boolean`

                  When true, guarantees schema validation on tool names and inputs

              - `BetaComputerToolset20260801 object`

                The computer toolset: a single `tools[]` entry (carrying no
                `name`) that declares the computer tool family. The model is
                served the family's tool with any members disabled via `configs`
                removed from its schema. Every member is enabled by default, zoom
                included. The single-tool options `display_number` and
                `enable_zoom` are not fields of a toolset entry — it carries only
                `type`, `configs`, and `cache_control`; zoom is controlled
                via `configs.zoom.enabled`.

                - `type: "computer_toolset_20260801"`

                - `cache_control: optional BetaCacheControlEphemeral or null`

                  Create a cache control breakpoint at this content block.

                - `configs: optional BetaComputerToolsetConfigs or null`

                  Sparse per-member overrides, keyed by member name. Absent, null, and {} are equivalent; a member's defaults apply wherever its key is absent.

                  - `type: optional BetaComputerTypeConfig or null`

                    `type`'s config overrides.

                    - `defer_loading: optional boolean or null`

                      Defer loading for this member. Must resolve to the same value on every enabled member of the toolset.

                    - `enabled: optional boolean or null`

                      Whether this member is offered to the model. Default is per member, per the toolset's documentation. A member whose enabled resolves false is withheld from the served schema.

                  - `cursor_position: optional BetaComputerCursorPositionConfig or null`

                    `cursor_position`'s config overrides.

                    - `defer_loading: optional boolean or null`

                      Defer loading for this member. Must resolve to the same value on every enabled member of the toolset.

                    - `enabled: optional boolean or null`

                      Whether this member is offered to the model. Default is per member, per the toolset's documentation. A member whose enabled resolves false is withheld from the served schema.

                  - `double_click: optional BetaComputerDoubleClickConfig or null`

                    `double_click`'s config overrides.

                    - `defer_loading: optional boolean or null`

                      Defer loading for this member. Must resolve to the same value on every enabled member of the toolset.

                    - `enabled: optional boolean or null`

                      Whether this member is offered to the model. Default is per member, per the toolset's documentation. A member whose enabled resolves false is withheld from the served schema.

                  - `hold_key: optional BetaComputerHoldKeyConfig or null`

                    `hold_key`'s config overrides.

                    - `defer_loading: optional boolean or null`

                      Defer loading for this member. Must resolve to the same value on every enabled member of the toolset.

                    - `enabled: optional boolean or null`

                      Whether this member is offered to the model. Default is per member, per the toolset's documentation. A member whose enabled resolves false is withheld from the served schema.

                  - `key: optional BetaComputerKeyConfig or null`

                    `key`'s config overrides.

                    - `defer_loading: optional boolean or null`

                      Defer loading for this member. Must resolve to the same value on every enabled member of the toolset.

                    - `enabled: optional boolean or null`

                      Whether this member is offered to the model. Default is per member, per the toolset's documentation. A member whose enabled resolves false is withheld from the served schema.

                  - `left_click: optional BetaComputerLeftClickConfig or null`

                    `left_click`'s config overrides.

                    - `defer_loading: optional boolean or null`

                      Defer loading for this member. Must resolve to the same value on every enabled member of the toolset.

                    - `enabled: optional boolean or null`

                      Whether this member is offered to the model. Default is per member, per the toolset's documentation. A member whose enabled resolves false is withheld from the served schema.

                  - `left_click_drag: optional BetaComputerLeftClickDragConfig or null`

                    `left_click_drag`'s config overrides.

                    - `defer_loading: optional boolean or null`

                      Defer loading for this member. Must resolve to the same value on every enabled member of the toolset.

                    - `enabled: optional boolean or null`

                      Whether this member is offered to the model. Default is per member, per the toolset's documentation. A member whose enabled resolves false is withheld from the served schema.

                  - `left_mouse_down: optional BetaComputerLeftMouseDownConfig or null`

                    `left_mouse_down`'s config overrides.

                    - `defer_loading: optional boolean or null`

                      Defer loading for this member. Must resolve to the same value on every enabled member of the toolset.

                    - `enabled: optional boolean or null`

                      Whether this member is offered to the model. Default is per member, per the toolset's documentation. A member whose enabled resolves false is withheld from the served schema.

                  - `left_mouse_up: optional BetaComputerLeftMouseUpConfig or null`

                    `left_mouse_up`'s config overrides.

                    - `defer_loading: optional boolean or null`

                      Defer loading for this member. Must resolve to the same value on every enabled member of the toolset.

                    - `enabled: optional boolean or null`

                      Whether this member is offered to the model. Default is per member, per the toolset's documentation. A member whose enabled resolves false is withheld from the served schema.

                  - `middle_click: optional BetaComputerMiddleClickConfig or null`

                    `middle_click`'s config overrides.

                    - `defer_loading: optional boolean or null`

                      Defer loading for this member. Must resolve to the same value on every enabled member of the toolset.

                    - `enabled: optional boolean or null`

                      Whether this member is offered to the model. Default is per member, per the toolset's documentation. A member whose enabled resolves false is withheld from the served schema.

                  - `mouse_move: optional BetaComputerMouseMoveConfig or null`

                    `mouse_move`'s config overrides.

                    - `defer_loading: optional boolean or null`

                      Defer loading for this member. Must resolve to the same value on every enabled member of the toolset.

                    - `enabled: optional boolean or null`

                      Whether this member is offered to the model. Default is per member, per the toolset's documentation. A member whose enabled resolves false is withheld from the served schema.

                  - `right_click: optional BetaComputerRightClickConfig or null`

                    `right_click`'s config overrides.

                    - `defer_loading: optional boolean or null`

                      Defer loading for this member. Must resolve to the same value on every enabled member of the toolset.

                    - `enabled: optional boolean or null`

                      Whether this member is offered to the model. Default is per member, per the toolset's documentation. A member whose enabled resolves false is withheld from the served schema.

                  - `screenshot: optional BetaComputerScreenshotConfig or null`

                    `screenshot`'s config overrides.

                    - `defer_loading: optional boolean or null`

                      Defer loading for this member. Must resolve to the same value on every enabled member of the toolset.

                    - `enabled: optional boolean or null`

                      Whether this member is offered to the model. Default is per member, per the toolset's documentation. A member whose enabled resolves false is withheld from the served schema.

                  - `scroll: optional BetaComputerScrollConfig or null`

                    `scroll`'s config overrides.

                    - `defer_loading: optional boolean or null`

                      Defer loading for this member. Must resolve to the same value on every enabled member of the toolset.

                    - `enabled: optional boolean or null`

                      Whether this member is offered to the model. Default is per member, per the toolset's documentation. A member whose enabled resolves false is withheld from the served schema.

                  - `triple_click: optional BetaComputerTripleClickConfig or null`

                    `triple_click`'s config overrides.

                    - `defer_loading: optional boolean or null`

                      Defer loading for this member. Must resolve to the same value on every enabled member of the toolset.

                    - `enabled: optional boolean or null`

                      Whether this member is offered to the model. Default is per member, per the toolset's documentation. A member whose enabled resolves false is withheld from the served schema.

                  - `wait: optional BetaComputerWaitConfig or null`

                    `wait`'s config overrides.

                    - `defer_loading: optional boolean or null`

                      Defer loading for this member. Must resolve to the same value on every enabled member of the toolset.

                    - `enabled: optional boolean or null`

                      Whether this member is offered to the model. Default is per member, per the toolset's documentation. A member whose enabled resolves false is withheld from the served schema.

                  - `zoom: optional BetaComputerZoomConfig or null`

                    `zoom`'s config overrides.

                    - `defer_loading: optional boolean or null`

                      Defer loading for this member. Must resolve to the same value on every enabled member of the toolset.

                    - `enabled: optional boolean or null`

                      Whether this member is offered to the model. Default is per member, per the toolset's documentation. A member whose enabled resolves false is withheld from the served schema.

              - `BetaToolTextEditor20250124 object`

                - `type: "text_editor_20250124"`

                - `name: "str_replace_editor"`

                  Name of the tool.

                  This is how the tool will be called by the model and in `tool_use` blocks.

                - `allowed_callers: optional array of "direct" or "code_execution_20250825" or "code_execution_20260120" or "code_execution_20260521"`

                  - `"direct"`

                  - `"code_execution_20250825"`

                  - `"code_execution_20260120"`

                  - `"code_execution_20260521"`

                - `cache_control: optional BetaCacheControlEphemeral or null`

                  Create a cache control breakpoint at this content block.

                - `defer_loading: optional boolean`

                  If true, tool will not be included in initial system prompt. Only loaded when returned via tool_reference from tool search.

                - `input_examples: optional array of map[unknown]`

                - `strict: optional boolean`

                  When true, guarantees schema validation on tool names and inputs

              - `BetaToolTextEditor20250429 object`

                - `type: "text_editor_20250429"`

                - `name: "str_replace_based_edit_tool"`

                  Name of the tool.

                  This is how the tool will be called by the model and in `tool_use` blocks.

                - `allowed_callers: optional array of "direct" or "code_execution_20250825" or "code_execution_20260120" or "code_execution_20260521"`

                  - `"direct"`

                  - `"code_execution_20250825"`

                  - `"code_execution_20260120"`

                  - `"code_execution_20260521"`

                - `cache_control: optional BetaCacheControlEphemeral or null`

                  Create a cache control breakpoint at this content block.

                - `defer_loading: optional boolean`

                  If true, tool will not be included in initial system prompt. Only loaded when returned via tool_reference from tool search.

                - `input_examples: optional array of map[unknown]`

                - `strict: optional boolean`

                  When true, guarantees schema validation on tool names and inputs

              - `BetaToolTextEditor20250728 object`

                - `type: "text_editor_20250728"`

                - `name: "str_replace_based_edit_tool"`

                  Name of the tool.

                  This is how the tool will be called by the model and in `tool_use` blocks.

                - `allowed_callers: optional array of "direct" or "code_execution_20250825" or "code_execution_20260120" or "code_execution_20260521"`

                  - `"direct"`

                  - `"code_execution_20250825"`

                  - `"code_execution_20260120"`

                  - `"code_execution_20260521"`

                - `cache_control: optional BetaCacheControlEphemeral or null`

                  Create a cache control breakpoint at this content block.

                - `defer_loading: optional boolean`

                  If true, tool will not be included in initial system prompt. Only loaded when returned via tool_reference from tool search.

                - `input_examples: optional array of map[unknown]`

                - `max_characters: optional number or null`

                  Maximum number of characters to display when viewing a file. If not specified, defaults to displaying the full file.

                  minimum: 1

                - `strict: optional boolean`

                  When true, guarantees schema validation on tool names and inputs

              - `BetaWebSearchTool20250305 object`

                - `type: "web_search_20250305"`

                - `name: "web_search"`

                  Name of the tool.

                  This is how the tool will be called by the model and in `tool_use` blocks.

                - `allowed_callers: optional array of "direct" or "code_execution_20250825" or "code_execution_20260120" or "code_execution_20260521"`

                  - `"direct"`

                  - `"code_execution_20250825"`

                  - `"code_execution_20260120"`

                  - `"code_execution_20260521"`

                - `allowed_domains: optional array of string or null`

                  If provided, only these domains will be included in results. Cannot be used alongside `blocked_domains`.

                - `blocked_domains: optional array of string or null`

                  If provided, these domains will never appear in results. Cannot be used alongside `allowed_domains`.

                - `cache_control: optional BetaCacheControlEphemeral or null`

                  Create a cache control breakpoint at this content block.

                - `defer_loading: optional boolean`

                  If true, tool will not be included in initial system prompt. Only loaded when returned via tool_reference from tool search.

                - `max_uses: optional number or null`

                  Maximum number of times the tool can be used in the API request.

                  minimum: 1

                - `strict: optional boolean`

                  When true, guarantees schema validation on tool names and inputs

                - `user_location: optional BetaUserLocation or null`

                  Parameters for the user's location. Used to provide more relevant search results.

                  - `type: "approximate"`

                  - `city: optional string or null`

                    The city of the user.

                    minLength: 1, maxLength: 255

                  - `country: optional string or null`

                    The two letter [ISO country code](https://en.wikipedia.org/wiki/ISO_3166-1_alpha-2) of the user.

                    minLength: 2, maxLength: 2

                  - `region: optional string or null`

                    The region of the user.

                    minLength: 1, maxLength: 255

                  - `timezone: optional string or null`

                    The [IANA timezone](https://nodatime.org/TimeZones) of the user.

                    minLength: 1, maxLength: 255

              - `BetaWebFetchTool20250910 object`

                - `type: "web_fetch_20250910"`

                - `name: "web_fetch"`

                  Name of the tool.

                  This is how the tool will be called by the model and in `tool_use` blocks.

                - `allowed_callers: optional array of "direct" or "code_execution_20250825" or "code_execution_20260120" or "code_execution_20260521"`

                  - `"direct"`

                  - `"code_execution_20250825"`

                  - `"code_execution_20260120"`

                  - `"code_execution_20260521"`

                - `allowed_domains: optional array of string or null`

                  List of domains to allow fetching from

                - `blocked_domains: optional array of string or null`

                  List of domains to block fetching from

                - `cache_control: optional BetaCacheControlEphemeral or null`

                  Create a cache control breakpoint at this content block.

                - `citations: optional BetaCitationsConfigParam or null`

                  Citations configuration for fetched documents. Citations are disabled by default.

                - `defer_loading: optional boolean`

                  If true, tool will not be included in initial system prompt. Only loaded when returned via tool_reference from tool search.

                - `max_content_tokens: optional number or null`

                  Maximum number of tokens used by including web page text content in the context. The limit is approximate and does not apply to binary content such as PDFs.

                  minimum: 1

                - `max_uses: optional number or null`

                  Maximum number of times the tool can be used in the API request.

                  minimum: 1

                - `strict: optional boolean`

                  When true, guarantees schema validation on tool names and inputs

                - `url_sources: optional BetaWebFetchURLSources or null`

                  Which sources contribute to the set of URLs the tool may fetch. Omitted means every source.

                  - `client_tool_results: optional BetaWebFetchURLSourceAll or BetaWebFetchURLSourceNone or BetaWebFetchURLSourceOnly or BetaWebFetchURLSourceExcept`

                    Which client tools' results contribute fetchable URLs: "all", "none", or an only or except list of client tool names from tools[].

                    - `BetaWebFetchURLSourceAll object`

                      The `url_sources` variant under which a source contributes in
                      full: every result of the tool filter's source, or all user input.

                      - `type: "all"`

                    - `BetaWebFetchURLSourceNone object`

                      The `url_sources` variant under which a source contributes nothing:
                      no result of the tool filter's source, or no user input.

                      - `type: "none"`

                    - `BetaWebFetchURLSourceOnly object`

                      The tool filter variant under which only the named tools' results
                      contribute.

                      - `type: "only"`

                      - `tools: array of BetaWebFetchURLSourceToolReference`

                        - `type: "tool_reference"`

                        - `name: string`

                    - `BetaWebFetchURLSourceExcept object`

                      The tool filter variant under which every result but the named
                      tools' contributes.

                      - `type: "except"`

                      - `tools: array of BetaWebFetchURLSourceToolReference`

                        - `type: "tool_reference"`

                        - `name: string`

                  - `server_tool_results: optional BetaWebFetchURLSourceAll or BetaWebFetchURLSourceNone or BetaWebFetchURLSourceOnly or BetaWebFetchURLSourceExcept`

                    Which server tools' results contribute fetchable URLs: "all", "none", or an only or except list of server tool names from tools[]; only web_search and web_fetch results ever contribute.

                    - `BetaWebFetchURLSourceAll object`

                      The `url_sources` variant under which a source contributes in
                      full: every result of the tool filter's source, or all user input.

                    - `BetaWebFetchURLSourceNone object`

                      The `url_sources` variant under which a source contributes nothing:
                      no result of the tool filter's source, or no user input.

                    - `BetaWebFetchURLSourceOnly object`

                      The tool filter variant under which only the named tools' results
                      contribute.

                    - `BetaWebFetchURLSourceExcept object`

                      The tool filter variant under which every result but the named
                      tools' contributes.

                  - `user_input: optional BetaWebFetchURLSourceAll or BetaWebFetchURLSourceNone`

                    Whether URLs in user messages are fetchable: "all" or "none".

                    - `BetaWebFetchURLSourceAll object`

                      The `url_sources` variant under which a source contributes in
                      full: every result of the tool filter's source, or all user input.

                    - `BetaWebFetchURLSourceNone object`

                      The `url_sources` variant under which a source contributes nothing:
                      no result of the tool filter's source, or no user input.

              - `BetaWebSearchTool20260209 object`

                - `type: "web_search_20260209"`

                - `name: "web_search"`

                  Name of the tool.

                  This is how the tool will be called by the model and in `tool_use` blocks.

                - `allowed_callers: optional array of "direct" or "code_execution_20250825" or "code_execution_20260120" or "code_execution_20260521"`

                  - `"direct"`

                  - `"code_execution_20250825"`

                  - `"code_execution_20260120"`

                  - `"code_execution_20260521"`

                - `allowed_domains: optional array of string or null`

                  If provided, only these domains will be included in results. Cannot be used alongside `blocked_domains`.

                - `blocked_domains: optional array of string or null`

                  If provided, these domains will never appear in results. Cannot be used alongside `allowed_domains`.

                - `cache_control: optional BetaCacheControlEphemeral or null`

                  Create a cache control breakpoint at this content block.

                - `defer_loading: optional boolean`

                  If true, tool will not be included in initial system prompt. Only loaded when returned via tool_reference from tool search.

                - `max_uses: optional number or null`

                  Maximum number of times the tool can be used in the API request.

                  minimum: 1

                - `strict: optional boolean`

                  When true, guarantees schema validation on tool names and inputs

                - `user_location: optional BetaUserLocation or null`

                  Parameters for the user's location. Used to provide more relevant search results.

              - `BetaWebFetchTool20260209 object`

                - `type: "web_fetch_20260209"`

                - `name: "web_fetch"`

                  Name of the tool.

                  This is how the tool will be called by the model and in `tool_use` blocks.

                - `allowed_callers: optional array of "direct" or "code_execution_20250825" or "code_execution_20260120" or "code_execution_20260521"`

                  - `"direct"`

                  - `"code_execution_20250825"`

                  - `"code_execution_20260120"`

                  - `"code_execution_20260521"`

                - `allowed_domains: optional array of string or null`

                  List of domains to allow fetching from

                - `blocked_domains: optional array of string or null`

                  List of domains to block fetching from

                - `cache_control: optional BetaCacheControlEphemeral or null`

                  Create a cache control breakpoint at this content block.

                - `citations: optional BetaCitationsConfigParam or null`

                  Citations configuration for fetched documents. Citations are disabled by default.

                - `defer_loading: optional boolean`

                  If true, tool will not be included in initial system prompt. Only loaded when returned via tool_reference from tool search.

                - `max_content_tokens: optional number or null`

                  Maximum number of tokens used by including web page text content in the context. The limit is approximate and does not apply to binary content such as PDFs.

                  minimum: 1

                - `max_uses: optional number or null`

                  Maximum number of times the tool can be used in the API request.

                  minimum: 1

                - `strict: optional boolean`

                  When true, guarantees schema validation on tool names and inputs

                - `url_sources: optional BetaWebFetchURLSources or null`

                  Which sources contribute to the set of URLs the tool may fetch. Omitted means every source.

              - `BetaWebFetchTool20260309 object`

                Web fetch tool with use_cache parameter for bypassing cached content.

                - `type: "web_fetch_20260309"`

                - `name: "web_fetch"`

                  Name of the tool.

                  This is how the tool will be called by the model and in `tool_use` blocks.

                - `allowed_callers: optional array of "direct" or "code_execution_20250825" or "code_execution_20260120" or "code_execution_20260521"`

                  - `"direct"`

                  - `"code_execution_20250825"`

                  - `"code_execution_20260120"`

                  - `"code_execution_20260521"`

                - `allowed_domains: optional array of string or null`

                  List of domains to allow fetching from

                - `blocked_domains: optional array of string or null`

                  List of domains to block fetching from

                - `cache_control: optional BetaCacheControlEphemeral or null`

                  Create a cache control breakpoint at this content block.

                - `citations: optional BetaCitationsConfigParam or null`

                  Citations configuration for fetched documents. Citations are disabled by default.

                - `defer_loading: optional boolean`

                  If true, tool will not be included in initial system prompt. Only loaded when returned via tool_reference from tool search.

                - `max_content_tokens: optional number or null`

                  Maximum number of tokens used by including web page text content in the context. The limit is approximate and does not apply to binary content such as PDFs.

                  minimum: 1

                - `max_uses: optional number or null`

                  Maximum number of times the tool can be used in the API request.

                  minimum: 1

                - `strict: optional boolean`

                  When true, guarantees schema validation on tool names and inputs

                - `url_sources: optional BetaWebFetchURLSources or null`

                  Which sources contribute to the set of URLs the tool may fetch. Omitted means every source.

                - `use_cache: optional boolean`

                  Whether to use cached content. Set to false to bypass the cache and fetch fresh content. Only set to false when the user explicitly requests fresh content or when fetching rapidly-changing sources.

              - `BetaWebSearchTool20260318 object`

                - `type: "web_search_20260318"`

                - `name: "web_search"`

                  Name of the tool.

                  This is how the tool will be called by the model and in `tool_use` blocks.

                - `allowed_callers: optional array of "direct" or "code_execution_20250825" or "code_execution_20260120" or "code_execution_20260521"`

                  - `"direct"`

                  - `"code_execution_20250825"`

                  - `"code_execution_20260120"`

                  - `"code_execution_20260521"`

                - `allowed_domains: optional array of string or null`

                  If provided, only these domains will be included in results. Cannot be used alongside `blocked_domains`.

                - `blocked_domains: optional array of string or null`

                  If provided, these domains will never appear in results. Cannot be used alongside `allowed_domains`.

                - `cache_control: optional BetaCacheControlEphemeral or null`

                  Create a cache control breakpoint at this content block.

                - `defer_loading: optional boolean`

                  If true, tool will not be included in initial system prompt. Only loaded when returned via tool_reference from tool search.

                - `max_uses: optional number or null`

                  Maximum number of times the tool can be used in the API request.

                  minimum: 1

                - `response_inclusion: optional "full" or "excluded"`

                  How this tool's result blocks appear in the API response when the result was consumed by a completed code_execution call in the same turn. 'full' returns the complete content (default). 'excluded' drops the nested server_tool_use and result block pair entirely. Results from direct calls, or from code_execution calls that paused before completing, are always returned in full so they can be sent back on the next turn.

                  - `"full"`

                  - `"excluded"`

                - `strict: optional boolean`

                  When true, guarantees schema validation on tool names and inputs

                - `user_location: optional BetaUserLocation or null`

                  Parameters for the user's location. Used to provide more relevant search results.

              - `BetaWebFetchTool20260318 object`

                - `type: "web_fetch_20260318"`

                - `name: "web_fetch"`

                  Name of the tool.

                  This is how the tool will be called by the model and in `tool_use` blocks.

                - `allowed_callers: optional array of "direct" or "code_execution_20250825" or "code_execution_20260120" or "code_execution_20260521"`

                  - `"direct"`

                  - `"code_execution_20250825"`

                  - `"code_execution_20260120"`

                  - `"code_execution_20260521"`

                - `allowed_domains: optional array of string or null`

                  List of domains to allow fetching from

                - `blocked_domains: optional array of string or null`

                  List of domains to block fetching from

                - `cache_control: optional BetaCacheControlEphemeral or null`

                  Create a cache control breakpoint at this content block.

                - `citations: optional BetaCitationsConfigParam or null`

                  Citations configuration for fetched documents. Citations are disabled by default.

                - `defer_loading: optional boolean`

                  If true, tool will not be included in initial system prompt. Only loaded when returned via tool_reference from tool search.

                - `max_content_tokens: optional number or null`

                  Maximum number of tokens used by including web page text content in the context. The limit is approximate and does not apply to binary content such as PDFs.

                  minimum: 1

                - `max_uses: optional number or null`

                  Maximum number of times the tool can be used in the API request.

                  minimum: 1

                - `response_inclusion: optional "full" or "excluded"`

                  How this tool's result blocks appear in the API response when the result was consumed by a completed code_execution call in the same turn. 'full' returns the complete content (default). 'excluded' drops the nested server_tool_use and result block pair entirely. Results from direct calls, or from code_execution calls that paused before completing, are always returned in full so they can be sent back on the next turn.

                  - `"full"`

                  - `"excluded"`

                - `strict: optional boolean`

                  When true, guarantees schema validation on tool names and inputs

                - `url_sources: optional BetaWebFetchURLSources or null`

                  Which sources contribute to the set of URLs the tool may fetch. Omitted means every source.

                - `use_cache: optional boolean`

                  Whether to use cached content. Set to false to bypass the cache and fetch fresh content. Only set to false when the user explicitly requests fresh content or when fetching rapidly-changing sources.

              - `BetaAdvisorTool20260301 object`

                - `type: "advisor_20260301"`

                - `model: Model`

                  The model that will complete your prompt.

                  See [models](https://docs.anthropic.com/en/docs/models-overview) for additional details and options.

                  - `"claude-opus-5-6"`

                    Powerful intelligence for coding, knowledge work, and long-running agents

                  - `"claude-sonnet-5-6"`

                    Efficient model for coding and agents

                  - `"claude-fable-5-2"`

                    Built for the most ambitious work in coding, enterprise workflows, and the sciences

                  - `"claude-mythos-5-2"`

                    Built for the most demanding cybersecurity and life sciences research, available through verification programs

                  - `"claude-haiku-5-5"`

                    Fastest model for high-volume, real-time tasks

                  - `"claude-sonnet-5-5"`

                    Efficient model for coding and agents

                  - `"claude-fable-5-1"`

                    Frontier intelligence for ambitious tasks across coding, scientific discovery, and enterprise workflows

                  - `"claude-opus-5-5"`

                    Powerful intelligence for coding, knowledge work, and long-running agents

                  - `"claude-mythos-5-1"`

                    Our most capable model for cybersecurity and biology research, available through trusted access programs

                  - `"claude-sonnet-5"`

                    Efficient model for coding and agents

                  - `"claude-fable-5"`

                    Next generation of intelligence for the hardest knowledge work and coding problems

                  - `"claude-mythos-5"`

                    Most capable model for cybersecurity and biology research

                  - `"claude-opus-5"`

                    Powerful intelligence for long-running agents and coding

                  - `"claude-opus-4-8"`

                    Powerful intelligence for long-running agents and coding

                  - `"claude-opus-4-7"`

                    Powerful intelligence for long-running agents and coding

                  - `"claude-opus-4-6"`

                    Powerful intelligence for long-running agents and coding

                  - `"claude-sonnet-4-6"`

                    Best combination of speed and intelligence

                  - `"claude-haiku-4-5"`

                  - `"claude-haiku-4-5-20251001"`

                  - `"claude-opus-4-5"`

                    **Deprecated**: Will reach end-of-life on January 22, 2027. Please migrate to claude-opus-5-5. Visit https://docs.anthropic.com/en/docs/resources/model-deprecations for more information.

                    Powerful intelligence for long-running agents and coding

                  - `"claude-opus-4-5-20251101"`

                    **Deprecated**: Will reach end-of-life on January 22, 2027. Please migrate to claude-opus-5-5. Visit https://docs.anthropic.com/en/docs/resources/model-deprecations for more information.

                    Powerful intelligence for long-running agents and coding

                  - `string`

                - `name: "advisor"`

                  Name of the tool.

                  This is how the tool will be called by the model and in `tool_use` blocks.

                - `allowed_callers: optional array of "direct" or "code_execution_20250825" or "code_execution_20260120" or "code_execution_20260521"`

                  - `"direct"`

                  - `"code_execution_20250825"`

                  - `"code_execution_20260120"`

                  - `"code_execution_20260521"`

                - `cache_control: optional BetaCacheControlEphemeral or null`

                  Create a cache control breakpoint at this content block.

                - `caching: optional BetaCacheControlEphemeral or null`

                  Caching for the advisor's own prompt. When set, each advisor call writes a cache entry at the given TTL so subsequent calls in the same conversation read the stable prefix. When omitted, the advisor prompt is not cached.

                - `defer_loading: optional boolean`

                  If true, tool will not be included in initial system prompt. Only loaded when returned via tool_reference from tool search.

                - `max_tokens: optional number or null`

                  Bounds the advisor's total output (thinking + text) per call. When the advisor hits this cap, the returned advisor_result or advisor_redacted_result block carries stop_reason='max_tokens', and a truncation note is appended to the advice text the worker model sees (inside the encrypted blob in redacted mode). When set, the API also passes the advisor its remaining-token budget, so the advisor shapes its output toward the cap. When omitted, the advisor model's default output cap applies and the API doesn't pass a budget.

                  minimum: 1024

                - `max_uses: optional number or null`

                  Maximum number of times the tool can be used in the API request.

                  minimum: 1

                - `strict: optional boolean`

                  When true, guarantees schema validation on tool names and inputs

              - `BetaToolSearchToolBM25_20251119 object`

                - `type: "tool_search_tool_bm25_20251119" or "tool_search_tool_bm25"`

                  - `"tool_search_tool_bm25_20251119"`

                  - `"tool_search_tool_bm25"`

                - `name: "tool_search_tool_bm25"`

                  Name of the tool.

                  This is how the tool will be called by the model and in `tool_use` blocks.

                - `allowed_callers: optional array of "direct" or "code_execution_20250825" or "code_execution_20260120" or "code_execution_20260521"`

                  - `"direct"`

                  - `"code_execution_20250825"`

                  - `"code_execution_20260120"`

                  - `"code_execution_20260521"`

                - `cache_control: optional BetaCacheControlEphemeral or null`

                  Create a cache control breakpoint at this content block.

                - `defer_loading: optional boolean`

                  If true, tool will not be included in initial system prompt. Only loaded when returned via tool_reference from tool search.

                - `strict: optional boolean`

                  When true, guarantees schema validation on tool names and inputs

              - `BetaToolSearchToolRegex20251119 object`

                - `type: "tool_search_tool_regex_20251119" or "tool_search_tool_regex"`

                  - `"tool_search_tool_regex_20251119"`

                  - `"tool_search_tool_regex"`

                - `name: "tool_search_tool_regex"`

                  Name of the tool.

                  This is how the tool will be called by the model and in `tool_use` blocks.

                - `allowed_callers: optional array of "direct" or "code_execution_20250825" or "code_execution_20260120" or "code_execution_20260521"`

                  - `"direct"`

                  - `"code_execution_20250825"`

                  - `"code_execution_20260120"`

                  - `"code_execution_20260521"`

                - `cache_control: optional BetaCacheControlEphemeral or null`

                  Create a cache control breakpoint at this content block.

                - `defer_loading: optional boolean`

                  If true, tool will not be included in initial system prompt. Only loaded when returned via tool_reference from tool search.

                - `strict: optional boolean`

                  When true, guarantees schema validation on tool names and inputs

              - `BetaMCPToolset object`

                Configuration for a group of tools from an MCP server.

                Allows configuring enabled status and defer_loading for all tools
                from an MCP server, with optional per-tool overrides.

                - `type: "mcp_toolset"`

                - `mcp_server_name: string`

                  Name of the MCP server to configure tools for

                  minLength: 1, maxLength: 255

                - `cache_control: optional BetaCacheControlEphemeral or null`

                  Create a cache control breakpoint at this content block.

                - `configs: optional map[BetaMCPToolConfig] or null`

                  Configuration overrides for specific tools, keyed by tool name

                  - `defer_loading: optional boolean`

                  - `enabled: optional boolean`

                - `default_config: optional BetaMCPToolDefaultConfig`

                  Default configuration applied to all tools from this server

                  - `defer_loading: optional boolean`

                  - `enabled: optional boolean`

                - `tools: optional array of BetaMCPToolParam or null`

                  The server's tool listing, pinned: when present, the server is not asked for its tools before sampling and exactly these entries, with `default_config` and `configs` applied, are the toolset's tools. Copy it from the `mcp_tool_listing` block of an earlier response.

                  - `input_schema: map[unknown]`

                    The tool's input schema as the MCP server lists it, verbatim.

                  - `name: string`

                    The tool's name as the MCP server lists it (not prefixed with the server name).

                    minLength: 1

                  - `description: optional string or null`

                    The tool's description as the MCP server lists it.

              - `BetaWaitTool20261101 object`

                The tool that the model calls when it has nothing to do until a running
                tool call has a result.

                Declare it from the first request of a conversation, so that `tools` does not
                change midway. A request must declare it once `messages` holds a `tool_result`
                whose `status` is `running`, or a later result for the same call.

                The API does not wait. After a `wait` call, send your next request when a
                result is ready, or when any `timeout_seconds` in the `wait` call's input or
                your `max_wait_seconds` has passed. In that request, answer the `wait` call
                with a `tool_result` of its own, and send each ready result as a `tool_result`
                with the `tool_use_id` of the call that it belongs to.

                - `type: "wait_20261101"`

                - `name: "wait"`

                  Name of the tool.

                  This is how the tool will be called by the model and in `tool_use` blocks.

                - `cache_control: optional BetaCacheControlEphemeral or null`

                  Create a cache control breakpoint at this content block.

                - `max_wait_seconds: optional number`

                  The longest that one wait may last, in seconds. The model is told this limit. The API does not enforce it, so your code must end the wait.

                  minimum: 1, maximum: 86400

        - `cache_control: optional BetaCacheControlEphemeral or null`

          Create a cache control breakpoint at this content block.

      - `BetaRequestToolRemovalBlock object`

        Mid-conversation directive to withdraw a tool.

        `tool` references a tool (or MCP toolset) by name: one declared in the
        request's `tools` or defined earlier in `messages`. It is no longer
        offered to the model from this point in the conversation onward.

        - `type: "tool_removal"`

        - `tool: BetaToolChangeToolReference or BetaToolChangeMCPToolReference or BetaToolChangeMCPToolsetReference`

          - `BetaToolChangeToolReference object`

            Reference to a single tool, by the name the model uses to call it: a
            tool declared in `tools` or defined by an earlier `tool_addition`
            block. Does not accept the composed `{server}_{name}` form the server
            assigns to MCP-resolved tools; use `mcp_tool_reference` or
            `mcp_toolset_reference` for those.

          - `BetaToolChangeMCPToolReference object`

            Reference to a single MCP tool by its server and remote name; the
            same `server_name`/`name` pair `mcp_tool_use` carries.

          - `BetaToolChangeMCPToolsetReference object`

            Reference to every tool in the named MCP server's toolset.

        - `cache_control: optional BetaCacheControlEphemeral or null`

          Create a cache control breakpoint at this content block.

  - `BetaRequestToolAdditionBlock object`

    Mid-conversation directive to make a tool available.

    `tool` is a reference to a tool (or MCP toolset) declared in the
    request's `tools`. Under the `inline-tools-2026-09-15` beta it may
    instead be a reference to a tool defined earlier in `messages`, or a
    `tool_definition` object that carries an inline tool definition in
    `definition` (the same object a `tools` entry holds). An `mcp_toolset`
    definition also requires `mcp-client-2026-09-15` or a later MCP beta. The tool is
    offered to the model from this point in the conversation onward.

  - `BetaRequestToolRemovalBlock object`

    Mid-conversation directive to withdraw a tool.

    `tool` references a tool (or MCP toolset) by name: one declared in the
    request's `tools` or defined earlier in `messages`. It is no longer
    offered to the model from this point in the conversation onward.

  - `BetaMCPToolListingBlockParam object`

    The tool listing an MCP server returned while an earlier response was
    produced, as that response carried it. Send the assistant message back
    unchanged, this block included, and the server uses this listing for the
    matching `mcp_toolset` instead of asking the MCP server again.

    - `type: "mcp_tool_listing"`

    - `mcp_server_name: string`

      The name of the MCP server this listing came from, as `mcp_servers` declares it.

      minLength: 1, maxLength: 255

    - `tools: array of BetaMCPToolParam`

      The server's tools, exactly as the response listed them.

      - `input_schema: map[unknown]`

        The tool's input schema as the MCP server lists it, verbatim.

      - `name: string`

        The tool's name as the MCP server lists it (not prefixed with the server name).

        minLength: 1

      - `description: optional string or null`

        The tool's description as the MCP server lists it.

  - `BetaFallbackBlockParam object`

    A `fallback` block echoed back from a prior response.

    Accepted in `messages[].content` and not rendered into the prompt; not
    validated against the request's `fallbacks` chain or top-level `model`.

    When you send the assistant turn back, keep this block in its
    original position. The block marks the boundary between content produced
    before and after a fallback hop, and the server relies on that boundary
    to validate the turn: when thinking runs flank the boundary, omitting
    the block merges them into one span the server cannot validate (the
    request is rejected), and moving it into the middle of a single run is
    likewise rejected; between non-thinking blocks the block's placement has
    no effect on thinking validation.

    Some blocks from before the turn's final `fallback` block must be left
    out when you send the turn back, and no `tool_result` is sent for a
    `tool_use` block you left out.

    See the [refusals and fallback guide](https://platform.claude.com/docs/en/build-with-claude/refusals-and-fallback?sdk=http#continuing-the-conversation) to learn which blocks to keep.

    - `type: "fallback"`

    - `from: BetaFallbackInfoParam`

      Identifies one hop of a fallback transition.

      - `model: Model`

        The model that will complete your prompt.

        See [models](https://docs.anthropic.com/en/docs/models-overview) for additional details and options.

    - `to: BetaFallbackInfoParam`

      Identifies one hop of a fallback transition.

    - `trigger: optional unknown`

      The response block's `trigger`, echoed verbatim. Accepted and ignored by the server; any object or `null` is allowed.

### Beta Content Block Source

- `BetaContentBlockSource object`

  - `type: "content"`

  - `content: string or array of BetaContentBlockSourceContent`

    - `string`

    - `BetaContentBlockSourceContent = array of BetaContentBlockSourceContent`

      - `BetaTextBlockParam object`

        - `type: "text"`

        - `text: string`

          minLength: 1

        - `cache_control: optional BetaCacheControlEphemeral or null`

          Create a cache control breakpoint at this content block.

          - `type: "ephemeral"`

          - `ttl: optional "5m" or "1h"`

            The time-to-live for the cache control breakpoint.

            This may be one the following values:

            - `5m`: 5 minutes
            - `1h`: 1 hour

            Defaults to `5m`. See [prompt caching pricing](https://platform.claude.com/docs/en/build-with-claude/prompt-caching?sdk=http) for details.

            - `"5m"`

            - `"1h"`

        - `citations: optional array of BetaTextCitationParam or null`

          - `BetaCitationCharLocationParam object`

            - `type: "char_location"`

            - `cited_text: string`

            - `document_index: number`

              minimum: 0

            - `document_title: string or null`

              minLength: 1, maxLength: 500

            - `end_char_index: number`

            - `start_char_index: number`

              minimum: 0

          - `BetaCitationPageLocationParam object`

            - `type: "page_location"`

            - `cited_text: string`

            - `document_index: number`

              minimum: 0

            - `document_title: string or null`

              minLength: 1, maxLength: 500

            - `end_page_number: number`

            - `start_page_number: number`

              minimum: 1

          - `BetaCitationContentBlockLocationParam object`

            - `type: "content_block_location"`

            - `cited_text: string`

              The full text of the cited block range, concatenated.

              Always equals the contents of `content[start_block_index:end_block_index]` joined together. The text block is the minimal citable unit; this field is never a substring of a single block. Not counted toward output tokens, and not counted toward input tokens when sent back in subsequent turns.

            - `document_index: number`

              minimum: 0

            - `document_title: string or null`

              minLength: 1, maxLength: 500

            - `end_block_index: number`

              Exclusive 0-based end index of the cited block range in the source's `content` array.

              Always greater than `start_block_index`; a single-block citation has `end_block_index = start_block_index + 1`.

            - `start_block_index: number`

              0-based index of the first cited block in the source's `content` array.

              minimum: 0

          - `BetaCitationWebSearchResultLocationParam object`

            - `type: "web_search_result_location"`

            - `cited_text: string`

            - `encrypted_index: string`

            - `title: string or null`

              minLength: 1, maxLength: 512

            - `url: string`

              minLength: 1

          - `BetaCitationSearchResultLocationParam object`

            - `type: "search_result_location"`

            - `cited_text: string`

              The full text of the cited block range, concatenated.

              Always equals the contents of `content[start_block_index:end_block_index]` joined together. The text block is the minimal citable unit; this field is never a substring of a single block. Not counted toward output tokens, and not counted toward input tokens when sent back in subsequent turns.

            - `end_block_index: number`

              Exclusive 0-based end index of the cited block range in the source's `content` array.

              Always greater than `start_block_index`; a single-block citation has `end_block_index = start_block_index + 1`.

            - `search_result_index: number`

              0-based index of the cited search result among all `search_result` content blocks in the request, in the order they appear across messages and tool results.

              Counted separately from `document_index`; server-side web search results are not included in this count.

              minimum: 0

            - `source: string`

            - `start_block_index: number`

              0-based index of the first cited block in the source's `content` array.

              minimum: 0

            - `title: string or null`

      - `BetaImageBlockParam object`

        - `type: "image"`

        - `source: BetaBase64ImageSource or BetaURLImageSource or BetaFileImageSource`

          - `BetaBase64ImageSource object`

            - `type: "base64"`

            - `data: string`

              format: byte

            - `media_type: "image/jpeg" or "image/png" or "image/gif" or "image/webp"`

              - `"image/jpeg"`

              - `"image/png"`

              - `"image/gif"`

              - `"image/webp"`

          - `BetaURLImageSource object`

            - `type: "url"`

            - `url: string`

          - `BetaFileImageSource object`

            - `type: "file"`

            - `file_id: string`

        - `cache_control: optional BetaCacheControlEphemeral or null`

          Create a cache control breakpoint at this content block.

        - `transformations: optional BetaImageTransformationsParam or null`

          Configures the transformations the server applies to this image before the model observes it. Each key names a condition the server transforms images for; its value selects the transformation applied. Omitted keys keep their default behavior, and an empty object is equivalent to omitting the field.

          - `oversized_image: optional "downsize" or "error"`

            What the server does when this image exceeds the model's maximum image size. `"downsize"` (the default) scales the image down to fit, which changes the dimensions the model observes without telling you. `"error"` instead rejects the request with a 400 error naming the image's dimensions and the largest dimensions that fit, so you can scale the image deliberately — your image is never silently scaled down.

            - `"downsize"`

            - `"error"`

### Beta Content Block Source Content

- `BetaContentBlockSourceContent = BetaTextBlockParam or BetaImageBlockParam`

  - `BetaTextBlockParam object`

    - `type: "text"`

    - `text: string`

      minLength: 1

    - `cache_control: optional BetaCacheControlEphemeral or null`

      Create a cache control breakpoint at this content block.

      - `type: "ephemeral"`

      - `ttl: optional "5m" or "1h"`

        The time-to-live for the cache control breakpoint.

        This may be one the following values:

        - `5m`: 5 minutes
        - `1h`: 1 hour

        Defaults to `5m`. See [prompt caching pricing](https://platform.claude.com/docs/en/build-with-claude/prompt-caching?sdk=http) for details.

        - `"5m"`

        - `"1h"`

    - `citations: optional array of BetaTextCitationParam or null`

      - `BetaCitationCharLocationParam object`

        - `type: "char_location"`

        - `cited_text: string`

        - `document_index: number`

          minimum: 0

        - `document_title: string or null`

          minLength: 1, maxLength: 500

        - `end_char_index: number`

        - `start_char_index: number`

          minimum: 0

      - `BetaCitationPageLocationParam object`

        - `type: "page_location"`

        - `cited_text: string`

        - `document_index: number`

          minimum: 0

        - `document_title: string or null`

          minLength: 1, maxLength: 500

        - `end_page_number: number`

        - `start_page_number: number`

          minimum: 1

      - `BetaCitationContentBlockLocationParam object`

        - `type: "content_block_location"`

        - `cited_text: string`

          The full text of the cited block range, concatenated.

          Always equals the contents of `content[start_block_index:end_block_index]` joined together. The text block is the minimal citable unit; this field is never a substring of a single block. Not counted toward output tokens, and not counted toward input tokens when sent back in subsequent turns.

        - `document_index: number`

          minimum: 0

        - `document_title: string or null`

          minLength: 1, maxLength: 500

        - `end_block_index: number`

          Exclusive 0-based end index of the cited block range in the source's `content` array.

          Always greater than `start_block_index`; a single-block citation has `end_block_index = start_block_index + 1`.

        - `start_block_index: number`

          0-based index of the first cited block in the source's `content` array.

          minimum: 0

      - `BetaCitationWebSearchResultLocationParam object`

        - `type: "web_search_result_location"`

        - `cited_text: string`

        - `encrypted_index: string`

        - `title: string or null`

          minLength: 1, maxLength: 512

        - `url: string`

          minLength: 1

      - `BetaCitationSearchResultLocationParam object`

        - `type: "search_result_location"`

        - `cited_text: string`

          The full text of the cited block range, concatenated.

          Always equals the contents of `content[start_block_index:end_block_index]` joined together. The text block is the minimal citable unit; this field is never a substring of a single block. Not counted toward output tokens, and not counted toward input tokens when sent back in subsequent turns.

        - `end_block_index: number`

          Exclusive 0-based end index of the cited block range in the source's `content` array.

          Always greater than `start_block_index`; a single-block citation has `end_block_index = start_block_index + 1`.

        - `search_result_index: number`

          0-based index of the cited search result among all `search_result` content blocks in the request, in the order they appear across messages and tool results.

          Counted separately from `document_index`; server-side web search results are not included in this count.

          minimum: 0

        - `source: string`

        - `start_block_index: number`

          0-based index of the first cited block in the source's `content` array.

          minimum: 0

        - `title: string or null`

  - `BetaImageBlockParam object`

    - `type: "image"`

    - `source: BetaBase64ImageSource or BetaURLImageSource or BetaFileImageSource`

      - `BetaBase64ImageSource object`

        - `type: "base64"`

        - `data: string`

          format: byte

        - `media_type: "image/jpeg" or "image/png" or "image/gif" or "image/webp"`

          - `"image/jpeg"`

          - `"image/png"`

          - `"image/gif"`

          - `"image/webp"`

      - `BetaURLImageSource object`

        - `type: "url"`

        - `url: string`

      - `BetaFileImageSource object`

        - `type: "file"`

        - `file_id: string`

    - `cache_control: optional BetaCacheControlEphemeral or null`

      Create a cache control breakpoint at this content block.

    - `transformations: optional BetaImageTransformationsParam or null`

      Configures the transformations the server applies to this image before the model observes it. Each key names a condition the server transforms images for; its value selects the transformation applied. Omitted keys keep their default behavior, and an empty object is equivalent to omitting the field.

      - `oversized_image: optional "downsize" or "error"`

        What the server does when this image exceeds the model's maximum image size. `"downsize"` (the default) scales the image down to fit, which changes the dimensions the model observes without telling you. `"error"` instead rejects the request with a 400 error naming the image's dimensions and the largest dimensions that fit, so you can scale the image deliberately — your image is never silently scaled down.

        - `"downsize"`

        - `"error"`

### Beta Context Management Config

- `BetaContextManagementConfig object`

  - `edits: optional array of BetaClearToolUses20250919Edit or BetaClearThinking20251015Edit or BetaCompact20260112Edit`

    List of context management edits to apply

    - `BetaClearToolUses20250919Edit object`

      - `type: "clear_tool_uses_20250919"`

      - `clear_at_least: optional BetaInputTokensClearAtLeast or null`

        Minimum number of tokens that must be cleared when triggered. Context will only be modified if at least this many tokens can be removed.

        - `type: "input_tokens"`

        - `value: number`

          minimum: 0

      - `clear_tool_inputs: optional boolean or array of string or null`

        Whether to clear all tool inputs (bool) or specific tool inputs to clear (list)

        - `boolean`

        - `array of string`

      - `exclude_tools: optional array of string or null`

        Tool names whose uses are preserved from clearing

      - `keep: optional BetaToolUsesKeep`

        Number of tool uses to retain in the conversation

        - `type: "tool_uses"`

        - `value: number`

          minimum: 0

      - `trigger: optional BetaInputTokensTrigger or BetaToolUsesTrigger`

        Condition that triggers the context management strategy

        - `BetaInputTokensTrigger object`

          - `type: "input_tokens"`

          - `value: number`

            minimum: 1

        - `BetaToolUsesTrigger object`

          - `type: "tool_uses"`

          - `value: number`

            minimum: 1

    - `BetaClearThinking20251015Edit object`

      - `type: "clear_thinking_20251015"`

      - `keep: optional BetaThinkingTurns or BetaAllThinkingTurns or "all"`

        Number of most recent assistant turns to keep thinking blocks for. Older turns will have their thinking blocks removed.

        - `BetaThinkingTurns object`

          - `type: "thinking_turns"`

          - `value: number`

            minimum: 1

        - `BetaAllThinkingTurns object`

          - `type: "all"`

        - `"all"`

    - `BetaCompact20260112Edit object`

      Automatically compact older context when reaching the configured trigger threshold.

      - `type: "compact_20260112"`

      - `instructions: optional string or null`

        Additional instructions for summarization.

      - `pause_after_compaction: optional boolean`

        Whether to pause after compaction and return the compaction block to the user.

      - `trigger: optional BetaInputTokensTrigger or null`

        When to trigger compaction. Defaults to 150000 input tokens.

### Beta Context Management Response

- `BetaContextManagementResponse object`

  - `applied_edits: array of BetaClearToolUses20250919EditResponse or BetaClearThinking20251015EditResponse`

    List of context management edits that were applied.

    - `BetaClearToolUses20250919EditResponse object`

      - `type: "clear_tool_uses_20250919"`

        The type of context management edit applied.

        default: clear_tool_uses_20250919

      - `cleared_input_tokens: number`

        Number of input tokens cleared by this edit.

        minimum: 0

      - `cleared_tool_uses: number`

        Number of tool uses that were cleared.

        minimum: 0

    - `BetaClearThinking20251015EditResponse object`

      - `type: "clear_thinking_20251015"`

        The type of context management edit applied.

        default: clear_thinking_20251015

      - `cleared_input_tokens: number`

        Number of input tokens cleared by this edit.

        minimum: 0

      - `cleared_thinking_turns: number`

        Number of thinking turns that were cleared.

        minimum: 0

### Beta Count Tokens Context Management Response

- `BetaCountTokensContextManagementResponse object`

  - `original_input_tokens: number`

    The original token count before context management was applied

### Beta Diagnostics

- `BetaDiagnostics object`

  Request-level diagnostics: why the prompt cache could not fully reuse
  the prefix of the request named by `diagnostics.previous_message_id`.

  - `cache_miss_reason: BetaCacheMissReason or null`

    Explains why the prompt cache could not fully reuse the prefix from the request identified by `diagnostics.previous_message_id`. `null` means diagnosis is still pending — the response was serialized before the background comparison completed.

    - `BetaCacheMissModelChanged object`

      A `cache_miss_reason` for a request whose `model` or `speed` differs from the previous request's.

      See the [cache diagnostics guide](https://platform.claude.com/docs/en/build-with-claude/cache-diagnostics?sdk=http#cache-miss-reason-types) to learn what to change for each reason.

      - `type: "model_changed"`

        default: model_changed

      - `cache_missed_input_tokens: number`

        Approximate number of input tokens that would have been read from cache had the prefix matched the previous request.

    - `BetaCacheMissSystemChanged object`

      A `cache_miss_reason` for a request whose `system` differs from the previous request's.

      See the [cache diagnostics guide](https://platform.claude.com/docs/en/build-with-claude/cache-diagnostics?sdk=http#cache-miss-reason-types) to learn what to change for each reason.

      - `type: "system_changed"`

        default: system_changed

      - `cache_missed_input_tokens: number`

        Approximate number of input tokens that would have been read from cache had the prefix matched the previous request.

    - `BetaCacheMissToolsChanged object`

      A `cache_miss_reason` for a request whose `tools` differ from the previous request's, for example because tools were added, removed, or reordered.

      See the [cache diagnostics guide](https://platform.claude.com/docs/en/build-with-claude/cache-diagnostics?sdk=http#cache-miss-reason-types) to learn what to change for each reason.

      - `type: "tools_changed"`

        default: tools_changed

      - `cache_missed_input_tokens: number`

        Approximate number of input tokens that would have been read from cache had the prefix matched the previous request.

    - `BetaCacheMissMessagesChanged object`

      A `cache_miss_reason` for a request whose `messages` differ from the previous request's in an earlier entry, instead of only having entries appended. The `model`, `system`, and `tools` match.

      See the [cache diagnostics guide](https://platform.claude.com/docs/en/build-with-claude/cache-diagnostics?sdk=http#cache-miss-reason-types) to learn what to change for each reason.

      - `type: "messages_changed"`

        default: messages_changed

      - `cache_missed_input_tokens: number`

        Approximate number of input tokens that would have been read from cache had the prefix matched the previous request.

    - `BetaCacheMissPreviousMessageNotFound object`

      A `cache_miss_reason` for when the API doesn't have a stored record of the request that `diagnostics.previous_message_id` references.

      This doesn't mean that this request changed.

      See the [cache diagnostics guide](https://platform.claude.com/docs/en/build-with-claude/cache-diagnostics?sdk=http#cache-miss-reason-types) to learn what to change for each reason.

      - `type: "previous_message_not_found"`

        default: previous_message_not_found

    - `BetaCacheMissUnavailable object`

      A `cache_miss_reason` for when the API can't give a diagnosis. The request itself was processed normally.

      This includes a request whose `model`, `system`, and `tools` match the previous request's but whose other prompt-affecting parameters, such as `thinking` or `tool_choice`, differ.

      See the [cache diagnostics guide](https://platform.claude.com/docs/en/build-with-claude/cache-diagnostics?sdk=http#cache-miss-reason-types) to learn what to change for each reason.

      - `type: "unavailable"`

        default: unavailable

### Beta Diagnostics Param

- `BetaDiagnosticsParam object`

  Request-level diagnostics. Currently carries the previous response
  id for prompt-cache divergence reporting.

  - `previous_message_id: optional string or null`

    The `id` (`msg_...`) from this client's previous /v1/messages response. The server compares that request's prompt fingerprint against this one and returns `diagnostics.cache_miss_reason` when the prompt-cache prefix could not be reused. Pass `null` on the first turn to opt in without a prior message to compare.

    maxLength: 256

### Beta Direct Caller

- `BetaDirectCaller object`

  Tool invocation directly from the model.

  - `type: "direct"`

### Beta Document Block

- `BetaDocumentBlock object`

  - `type: "document"`

    default: document

  - `citations: BetaCitationConfig or null`

    Citation configuration for the document

    - `enabled: boolean`

      default: false

  - `source: BetaBase64PDFSource or BetaPlainTextSource`

    - `BetaBase64PDFSource object`

      - `type: "base64"`

      - `data: string`

        format: byte

      - `media_type: "application/pdf"`

    - `BetaPlainTextSource object`

      - `type: "text"`

      - `data: string`

      - `media_type: "text/plain"`

  - `title: string or null`

    The title of the document

### Beta Encrypted Code Execution Result Block

- `BetaEncryptedCodeExecutionResultBlock object`

  The output and exit code of Python code that Claude ran with the code execution tool, with standard output in encrypted form.

  The API returns this block in place of `code_execution_result` when the code called the web search tool.

  See the [programmatic tool calling guide](https://platform.claude.com/docs/en/agents-and-tools/tool-use/programmatic-tool-calling?sdk=http) to learn more about programmatic tool calling.

  - `type: "encrypted_code_execution_result"`

    default: encrypted_code_execution_result

  - `content: array of BetaCodeExecutionOutputBlock`

    - `type: "code_execution_output"`

      default: code_execution_output

    - `file_id: string`

  - `encrypted_stdout: string`

  - `return_code: number`

  - `stderr: string`

### Beta Encrypted Code Execution Result Block Param

- `BetaEncryptedCodeExecutionResultBlockParam object`

  The output and exit code of Python code that Claude ran with the code execution tool, with standard output in encrypted form, sent back in a later request.

  - `type: "encrypted_code_execution_result"`

  - `content: array of BetaCodeExecutionOutputBlockParam`

    - `type: "code_execution_output"`

    - `file_id: string`

  - `encrypted_stdout: string`

  - `return_code: number`

  - `stderr: string`

### Beta End Turn Stop Details

- `BetaEndTurnStopDetails object`

  The model reached a natural stopping point.

  - `type: "end_turn"`

    default: end_turn

### Beta Fallback Block

- `BetaFallbackBlock object`

  Marks the point in `content` where one model's output gives way to the next.

  One block appears per hop where a preceding model actually ran this turn and
  declined. A turn where no preceding model ran and declined has no such
  boundary and carries no block — the signal for whether a fallback model
  served the response is the presence of a `fallback_message` entry in
  `usage.iterations`, not this block.

  The block is treated like a server-tool content block for streaming: it
  arrives via the standard `content_block_start` / `content_block_stop`
  pair and carries no deltas.

  - `type: "fallback"`

    default: fallback

  - `from: BetaFallbackInfo`

    The model whose output ends at this point — the model that declined at this hop. When the declining hop is the requested model, its `model` echoes the top-level `model` string the caller sent (alias or canonical); when the declining hop is a fallback model, its `model` is that model's canonical id.

    - `model: Model`

      The model that will complete your prompt.

      See [models](https://docs.anthropic.com/en/docs/models-overview) for additional details and options.

      - `"claude-opus-5-6"`

        Powerful intelligence for coding, knowledge work, and long-running agents

      - `"claude-sonnet-5-6"`

        Efficient model for coding and agents

      - `"claude-fable-5-2"`

        Built for the most ambitious work in coding, enterprise workflows, and the sciences

      - `"claude-mythos-5-2"`

        Built for the most demanding cybersecurity and life sciences research, available through verification programs

      - `"claude-haiku-5-5"`

        Fastest model for high-volume, real-time tasks

      - `"claude-sonnet-5-5"`

        Efficient model for coding and agents

      - `"claude-fable-5-1"`

        Frontier intelligence for ambitious tasks across coding, scientific discovery, and enterprise workflows

      - `"claude-opus-5-5"`

        Powerful intelligence for coding, knowledge work, and long-running agents

      - `"claude-mythos-5-1"`

        Our most capable model for cybersecurity and biology research, available through trusted access programs

      - `"claude-sonnet-5"`

        Efficient model for coding and agents

      - `"claude-fable-5"`

        Next generation of intelligence for the hardest knowledge work and coding problems

      - `"claude-mythos-5"`

        Most capable model for cybersecurity and biology research

      - `"claude-opus-5"`

        Powerful intelligence for long-running agents and coding

      - `"claude-opus-4-8"`

        Powerful intelligence for long-running agents and coding

      - `"claude-opus-4-7"`

        Powerful intelligence for long-running agents and coding

      - `"claude-opus-4-6"`

        Powerful intelligence for long-running agents and coding

      - `"claude-sonnet-4-6"`

        Best combination of speed and intelligence

      - `"claude-haiku-4-5"`

      - `"claude-haiku-4-5-20251001"`

      - `"claude-opus-4-5"`

        **Deprecated**: Will reach end-of-life on January 22, 2027. Please migrate to claude-opus-5-5. Visit https://docs.anthropic.com/en/docs/resources/model-deprecations for more information.

        Powerful intelligence for long-running agents and coding

      - `"claude-opus-4-5-20251101"`

        **Deprecated**: Will reach end-of-life on January 22, 2027. Please migrate to claude-opus-5-5. Visit https://docs.anthropic.com/en/docs/resources/model-deprecations for more information.

        Powerful intelligence for long-running agents and coding

      - `string`

  - `to: BetaFallbackInfo`

    The fallback model producing the content that follows this block. Its `model` is always the canonical id.

  - `trigger: BetaFallbackRefusalTrigger`

    What caused the `from` model to hand over at this hop.

    - `type: "refusal"`

      default: refusal

    - `category: "cyber" or "bio" or "frontier_llm" or 3 more or null`

      The policy category that triggered the `from` model's refusal at this hop. `null` when the refusal doesn't map to a named category. Same vocabulary as `stop_details.category`.

      - `"cyber"`

        The request could enable cyber harm, such as malware or exploit development. Benign cybersecurity work can also trigger this category.

      - `"bio"`

        The request could enable biological harm, such as dangerous lab methods. Beneficial life sciences work can also trigger this category.

      - `"frontier_llm"`

        The request may involve work that could speed up frontier AI development. Adjacent AI research work can also trigger this category.

      - `"reasoning_extraction"`

        The request asks the model to reproduce its internal reasoning in the response text. To get reasoning in a structured form instead, use [adaptive thinking](https://platform.claude.com/docs/en/build-with-claude/adaptive-thinking?sdk=http).

      - `"general_harms"`

        The request could be related to an area that was determined as harmful. Benign work might sometimes trigger this category.

      - `"cryptanalysis"`

        The request could help with research aimed at breaking widely used cryptography deployed in real-world systems, including legacy or deprecated schemes, or at solving the math problems that this cryptography relies on. Benign math and cybersecurity work can also trigger this category.

### Beta Fallback Block Param

- `BetaFallbackBlockParam object`

  A `fallback` block echoed back from a prior response.

  Accepted in `messages[].content` and not rendered into the prompt; not
  validated against the request's `fallbacks` chain or top-level `model`.

  When you send the assistant turn back, keep this block in its
  original position. The block marks the boundary between content produced
  before and after a fallback hop, and the server relies on that boundary
  to validate the turn: when thinking runs flank the boundary, omitting
  the block merges them into one span the server cannot validate (the
  request is rejected), and moving it into the middle of a single run is
  likewise rejected; between non-thinking blocks the block's placement has
  no effect on thinking validation.

  Some blocks from before the turn's final `fallback` block must be left
  out when you send the turn back, and no `tool_result` is sent for a
  `tool_use` block you left out.

  See the [refusals and fallback guide](https://platform.claude.com/docs/en/build-with-claude/refusals-and-fallback?sdk=http#continuing-the-conversation) to learn which blocks to keep.

  - `type: "fallback"`

  - `from: BetaFallbackInfoParam`

    Identifies one hop of a fallback transition.

    - `model: Model`

      The model that will complete your prompt.

      See [models](https://docs.anthropic.com/en/docs/models-overview) for additional details and options.

      - `"claude-opus-5-6"`

        Powerful intelligence for coding, knowledge work, and long-running agents

      - `"claude-sonnet-5-6"`

        Efficient model for coding and agents

      - `"claude-fable-5-2"`

        Built for the most ambitious work in coding, enterprise workflows, and the sciences

      - `"claude-mythos-5-2"`

        Built for the most demanding cybersecurity and life sciences research, available through verification programs

      - `"claude-haiku-5-5"`

        Fastest model for high-volume, real-time tasks

      - `"claude-sonnet-5-5"`

        Efficient model for coding and agents

      - `"claude-fable-5-1"`

        Frontier intelligence for ambitious tasks across coding, scientific discovery, and enterprise workflows

      - `"claude-opus-5-5"`

        Powerful intelligence for coding, knowledge work, and long-running agents

      - `"claude-mythos-5-1"`

        Our most capable model for cybersecurity and biology research, available through trusted access programs

      - `"claude-sonnet-5"`

        Efficient model for coding and agents

      - `"claude-fable-5"`

        Next generation of intelligence for the hardest knowledge work and coding problems

      - `"claude-mythos-5"`

        Most capable model for cybersecurity and biology research

      - `"claude-opus-5"`

        Powerful intelligence for long-running agents and coding

      - `"claude-opus-4-8"`

        Powerful intelligence for long-running agents and coding

      - `"claude-opus-4-7"`

        Powerful intelligence for long-running agents and coding

      - `"claude-opus-4-6"`

        Powerful intelligence for long-running agents and coding

      - `"claude-sonnet-4-6"`

        Best combination of speed and intelligence

      - `"claude-haiku-4-5"`

      - `"claude-haiku-4-5-20251001"`

      - `"claude-opus-4-5"`

        **Deprecated**: Will reach end-of-life on January 22, 2027. Please migrate to claude-opus-5-5. Visit https://docs.anthropic.com/en/docs/resources/model-deprecations for more information.

        Powerful intelligence for long-running agents and coding

      - `"claude-opus-4-5-20251101"`

        **Deprecated**: Will reach end-of-life on January 22, 2027. Please migrate to claude-opus-5-5. Visit https://docs.anthropic.com/en/docs/resources/model-deprecations for more information.

        Powerful intelligence for long-running agents and coding

      - `string`

  - `to: BetaFallbackInfoParam`

    Identifies one hop of a fallback transition.

  - `trigger: optional unknown`

    The response block's `trigger`, echoed verbatim. Accepted and ignored by the server; any object or `null` is allowed.

### Beta Fallback Credit Not Applied

- `BetaFallbackCreditNotApplied object`

  No reprice was applied; `reason` says why.

  - `type: "not_applied"`

    default: not_applied

  - `reason: "body_mismatch" or "continuation_excluded" or "continuation_only" or 9 more`

    Why the reprice was not applied.

    A closed enum; additions to the redemption-check vocabulary arrive as
    deliberate schema updates.

    - `"body_mismatch"`

    - `"continuation_excluded"`

    - `"continuation_only"`

    - `"expired"`

    - `"invalid_target_model"`

    - `"not_enabled"`

    - `"reprice_unavailable"`

    - `"temporarily_unavailable"`

    - `"variant_fields_present"`

    - `"wrong_organization"`

    - `"wrong_platform"`

    - `"wrong_workspace"`

  - `remove_to_redeem: optional array of string or null`

    Request fields to remove before retrying, so the retry can redeem this
    token.

    Present exactly when `reason` is `variant_fields_present` — never null,
    never an empty array; absent otherwise. Fields are named only from your own request, and only after
    the sealed variant hash matched. A served best-effort retry has already
    been billed at normal price; nothing redeems retroactively, but a corrected
    re-send inside the token's five-minute window can still redeem.

### Beta Fallback Credit Redeemed

- `BetaFallbackCreditRedeemed object`

  The reprice was applied: the retry is billed as if the conversation
  had been on the retry model all along.

  - `type: "redeemed"`

    default: redeemed

### Beta Fallback Credit Token Param

- `BetaFallbackCreditTokenParam object`

  Object form of `fallback_credit_token`: the token plus a redemption
  mode.

  Requires `anthropic-beta: fallback-credit-2026-07-01`; without that
  header the field accepts the bare string only. The bare string and the
  mode-less object are equivalent (both select `strict`), so wrapping
  an existing token changes nothing by itself.

  - `token: string`

    The opaque `fallback_credit_token` from a prior refusal's `stop_details` — the same string the bare-string form carries.

    minLength: 1, maxLength: 2048

  - `mode: optional "strict" or "best_effort"`

    How a failing token affects the retry. `strict` (the default, and the bare-string behavior): a failing redemption is a 400 and the retry is not served. `best_effort`: the retry is served either way — a token-layer failure no longer rejects the request; the retry proceeds at normal price and the outcome is reported on the response's `usage.fallback_credit`. Two failures stay hard in both modes: a malformed token, and combining `fallback_credit_token` with `fallbacks`.

    - `"strict"`

    - `"best_effort"`

### Beta Fallback Credit Usage

- `BetaFallbackCreditUsage object`

  Outcome of the `fallback_credit_token` presented on this request.

  - `status: BetaFallbackCreditRedeemed or BetaFallbackCreditNotApplied`

    Whether the fallback-credit reprice was applied to this response's billing.

    A union discriminated on `type`. `redeemed`: the retry is billed as if
    the conversation had been on the retry model all along — including when the
    resulting shift is zero because there was nothing to move. `not_applied`:
    no reprice was applied; the arm's `reason` says why.

    - `BetaFallbackCreditRedeemed object`

      The reprice was applied: the retry is billed as if the conversation
      had been on the retry model all along.

      - `type: "redeemed"`

        default: redeemed

    - `BetaFallbackCreditNotApplied object`

      No reprice was applied; `reason` says why.

      - `type: "not_applied"`

        default: not_applied

      - `reason: "body_mismatch" or "continuation_excluded" or "continuation_only" or 9 more`

        Why the reprice was not applied.

        A closed enum; additions to the redemption-check vocabulary arrive as
        deliberate schema updates.

        - `"body_mismatch"`

        - `"continuation_excluded"`

        - `"continuation_only"`

        - `"expired"`

        - `"invalid_target_model"`

        - `"not_enabled"`

        - `"reprice_unavailable"`

        - `"temporarily_unavailable"`

        - `"variant_fields_present"`

        - `"wrong_organization"`

        - `"wrong_platform"`

        - `"wrong_workspace"`

      - `remove_to_redeem: optional array of string or null`

        Request fields to remove before retrying, so the retry can redeem this
        token.

        Present exactly when `reason` is `variant_fields_present` — never null,
        never an empty array; absent otherwise. Fields are named only from your own request, and only after
        the sealed variant hash matched. A served best-effort retry has already
        been billed at normal price; nothing redeems retroactively, but a corrected
        re-send inside the token's five-minute window can still redeem.

### Beta Fallback Info

- `BetaFallbackInfo object`

  Identifies one hop of a fallback transition.

  - `model: Model`

    The model that will complete your prompt.

    See [models](https://docs.anthropic.com/en/docs/models-overview) for additional details and options.

    - `"claude-opus-5-6"`

      Powerful intelligence for coding, knowledge work, and long-running agents

    - `"claude-sonnet-5-6"`

      Efficient model for coding and agents

    - `"claude-fable-5-2"`

      Built for the most ambitious work in coding, enterprise workflows, and the sciences

    - `"claude-mythos-5-2"`

      Built for the most demanding cybersecurity and life sciences research, available through verification programs

    - `"claude-haiku-5-5"`

      Fastest model for high-volume, real-time tasks

    - `"claude-sonnet-5-5"`

      Efficient model for coding and agents

    - `"claude-fable-5-1"`

      Frontier intelligence for ambitious tasks across coding, scientific discovery, and enterprise workflows

    - `"claude-opus-5-5"`

      Powerful intelligence for coding, knowledge work, and long-running agents

    - `"claude-mythos-5-1"`

      Our most capable model for cybersecurity and biology research, available through trusted access programs

    - `"claude-sonnet-5"`

      Efficient model for coding and agents

    - `"claude-fable-5"`

      Next generation of intelligence for the hardest knowledge work and coding problems

    - `"claude-mythos-5"`

      Most capable model for cybersecurity and biology research

    - `"claude-opus-5"`

      Powerful intelligence for long-running agents and coding

    - `"claude-opus-4-8"`

      Powerful intelligence for long-running agents and coding

    - `"claude-opus-4-7"`

      Powerful intelligence for long-running agents and coding

    - `"claude-opus-4-6"`

      Powerful intelligence for long-running agents and coding

    - `"claude-sonnet-4-6"`

      Best combination of speed and intelligence

    - `"claude-haiku-4-5"`

    - `"claude-haiku-4-5-20251001"`

    - `"claude-opus-4-5"`

      **Deprecated**: Will reach end-of-life on January 22, 2027. Please migrate to claude-opus-5-5. Visit https://docs.anthropic.com/en/docs/resources/model-deprecations for more information.

      Powerful intelligence for long-running agents and coding

    - `"claude-opus-4-5-20251101"`

      **Deprecated**: Will reach end-of-life on January 22, 2027. Please migrate to claude-opus-5-5. Visit https://docs.anthropic.com/en/docs/resources/model-deprecations for more information.

      Powerful intelligence for long-running agents and coding

    - `string`

### Beta Fallback Info Param

- `BetaFallbackInfoParam object`

  Identifies one hop of a fallback transition.

  - `model: Model`

    The model that will complete your prompt.

    See [models](https://docs.anthropic.com/en/docs/models-overview) for additional details and options.

    - `"claude-opus-5-6"`

      Powerful intelligence for coding, knowledge work, and long-running agents

    - `"claude-sonnet-5-6"`

      Efficient model for coding and agents

    - `"claude-fable-5-2"`

      Built for the most ambitious work in coding, enterprise workflows, and the sciences

    - `"claude-mythos-5-2"`

      Built for the most demanding cybersecurity and life sciences research, available through verification programs

    - `"claude-haiku-5-5"`

      Fastest model for high-volume, real-time tasks

    - `"claude-sonnet-5-5"`

      Efficient model for coding and agents

    - `"claude-fable-5-1"`

      Frontier intelligence for ambitious tasks across coding, scientific discovery, and enterprise workflows

    - `"claude-opus-5-5"`

      Powerful intelligence for coding, knowledge work, and long-running agents

    - `"claude-mythos-5-1"`

      Our most capable model for cybersecurity and biology research, available through trusted access programs

    - `"claude-sonnet-5"`

      Efficient model for coding and agents

    - `"claude-fable-5"`

      Next generation of intelligence for the hardest knowledge work and coding problems

    - `"claude-mythos-5"`

      Most capable model for cybersecurity and biology research

    - `"claude-opus-5"`

      Powerful intelligence for long-running agents and coding

    - `"claude-opus-4-8"`

      Powerful intelligence for long-running agents and coding

    - `"claude-opus-4-7"`

      Powerful intelligence for long-running agents and coding

    - `"claude-opus-4-6"`

      Powerful intelligence for long-running agents and coding

    - `"claude-sonnet-4-6"`

      Best combination of speed and intelligence

    - `"claude-haiku-4-5"`

    - `"claude-haiku-4-5-20251001"`

    - `"claude-opus-4-5"`

      **Deprecated**: Will reach end-of-life on January 22, 2027. Please migrate to claude-opus-5-5. Visit https://docs.anthropic.com/en/docs/resources/model-deprecations for more information.

      Powerful intelligence for long-running agents and coding

    - `"claude-opus-4-5-20251101"`

      **Deprecated**: Will reach end-of-life on January 22, 2027. Please migrate to claude-opus-5-5. Visit https://docs.anthropic.com/en/docs/resources/model-deprecations for more information.

      Powerful intelligence for long-running agents and coding

    - `string`

### Beta Fallback Message Iteration Usage

- `BetaFallbackMessageIterationUsage object`

  Token usage for the fallback-model attempt of a server-side fallback request.

  The terminal entry of a fallback-served turn: when a fallback hop's
  output is the returned message, the entry for the iteration that
  completed it carries this type in place of `message`. A declined hop
  and the serving hop's earlier tool-loop iterations produce `message`
  entries. Whether a fallback model served the response is signalled by
  the presence of this entry in `usage.iterations`.

  - `type: "fallback_message"`

    Usage for the fallback-model attempt that served the response

    default: fallback_message

  - `cache_creation: BetaCacheCreation or null`

    Breakdown of cached tokens by TTL

    - `ephemeral_1h_input_tokens: number`

      The number of input tokens used to create the 1 hour cache entry.

      default: 0, minimum: 0

    - `ephemeral_5m_input_tokens: number`

      The number of input tokens used to create the 5 minute cache entry.

      default: 0, minimum: 0

  - `cache_creation_input_tokens: number`

    The number of input tokens used to create the cache entry.

    default: 0, minimum: 0

  - `cache_read_input_tokens: number`

    The number of input tokens read from the cache.

    default: 0, minimum: 0

  - `input_tokens: number`

    The number of input tokens which were used.

    minimum: 0

  - `model: Model`

    The model that will complete your prompt.

    See [models](https://docs.anthropic.com/en/docs/models-overview) for additional details and options.

    - `"claude-opus-5-6"`

      Powerful intelligence for coding, knowledge work, and long-running agents

    - `"claude-sonnet-5-6"`

      Efficient model for coding and agents

    - `"claude-fable-5-2"`

      Built for the most ambitious work in coding, enterprise workflows, and the sciences

    - `"claude-mythos-5-2"`

      Built for the most demanding cybersecurity and life sciences research, available through verification programs

    - `"claude-haiku-5-5"`

      Fastest model for high-volume, real-time tasks

    - `"claude-sonnet-5-5"`

      Efficient model for coding and agents

    - `"claude-fable-5-1"`

      Frontier intelligence for ambitious tasks across coding, scientific discovery, and enterprise workflows

    - `"claude-opus-5-5"`

      Powerful intelligence for coding, knowledge work, and long-running agents

    - `"claude-mythos-5-1"`

      Our most capable model for cybersecurity and biology research, available through trusted access programs

    - `"claude-sonnet-5"`

      Efficient model for coding and agents

    - `"claude-fable-5"`

      Next generation of intelligence for the hardest knowledge work and coding problems

    - `"claude-mythos-5"`

      Most capable model for cybersecurity and biology research

    - `"claude-opus-5"`

      Powerful intelligence for long-running agents and coding

    - `"claude-opus-4-8"`

      Powerful intelligence for long-running agents and coding

    - `"claude-opus-4-7"`

      Powerful intelligence for long-running agents and coding

    - `"claude-opus-4-6"`

      Powerful intelligence for long-running agents and coding

    - `"claude-sonnet-4-6"`

      Best combination of speed and intelligence

    - `"claude-haiku-4-5"`

    - `"claude-haiku-4-5-20251001"`

    - `"claude-opus-4-5"`

      **Deprecated**: Will reach end-of-life on January 22, 2027. Please migrate to claude-opus-5-5. Visit https://docs.anthropic.com/en/docs/resources/model-deprecations for more information.

      Powerful intelligence for long-running agents and coding

    - `"claude-opus-4-5-20251101"`

      **Deprecated**: Will reach end-of-life on January 22, 2027. Please migrate to claude-opus-5-5. Visit https://docs.anthropic.com/en/docs/resources/model-deprecations for more information.

      Powerful intelligence for long-running agents and coding

    - `string`

  - `output_tokens: number`

    The number of output tokens which were used.

    minimum: 0

### Beta Fallback Param

- `BetaFallbackParam object`

  One entry in the `fallbacks` chain on a `/v1/messages` request.

  `model` is required. The override fields (`max_tokens`, `thinking`,
  `output_config`, and `speed`) set the corresponding parameter for this
  attempt only and are validated as if the request were made to `model`.
  Any other key is rejected at parse time.

  - `model: Model`

    The model that will complete your prompt.

    See [models](https://docs.anthropic.com/en/docs/models-overview) for additional details and options.

    - `"claude-opus-5-6"`

      Powerful intelligence for coding, knowledge work, and long-running agents

    - `"claude-sonnet-5-6"`

      Efficient model for coding and agents

    - `"claude-fable-5-2"`

      Built for the most ambitious work in coding, enterprise workflows, and the sciences

    - `"claude-mythos-5-2"`

      Built for the most demanding cybersecurity and life sciences research, available through verification programs

    - `"claude-haiku-5-5"`

      Fastest model for high-volume, real-time tasks

    - `"claude-sonnet-5-5"`

      Efficient model for coding and agents

    - `"claude-fable-5-1"`

      Frontier intelligence for ambitious tasks across coding, scientific discovery, and enterprise workflows

    - `"claude-opus-5-5"`

      Powerful intelligence for coding, knowledge work, and long-running agents

    - `"claude-mythos-5-1"`

      Our most capable model for cybersecurity and biology research, available through trusted access programs

    - `"claude-sonnet-5"`

      Efficient model for coding and agents

    - `"claude-fable-5"`

      Next generation of intelligence for the hardest knowledge work and coding problems

    - `"claude-mythos-5"`

      Most capable model for cybersecurity and biology research

    - `"claude-opus-5"`

      Powerful intelligence for long-running agents and coding

    - `"claude-opus-4-8"`

      Powerful intelligence for long-running agents and coding

    - `"claude-opus-4-7"`

      Powerful intelligence for long-running agents and coding

    - `"claude-opus-4-6"`

      Powerful intelligence for long-running agents and coding

    - `"claude-sonnet-4-6"`

      Best combination of speed and intelligence

    - `"claude-haiku-4-5"`

    - `"claude-haiku-4-5-20251001"`

    - `"claude-opus-4-5"`

      **Deprecated**: Will reach end-of-life on January 22, 2027. Please migrate to claude-opus-5-5. Visit https://docs.anthropic.com/en/docs/resources/model-deprecations for more information.

      Powerful intelligence for long-running agents and coding

    - `"claude-opus-4-5-20251101"`

      **Deprecated**: Will reach end-of-life on January 22, 2027. Please migrate to claude-opus-5-5. Visit https://docs.anthropic.com/en/docs/resources/model-deprecations for more information.

      Powerful intelligence for long-running agents and coding

    - `string`

  - `max_tokens: optional number or null`

    The `max_tokens` for the fallback attempt that uses this `fallbacks` entry's `model`, in place of the request's `max_tokens`. If you leave it out or set it to `null`, the attempt uses the request's `max_tokens`.

    See the [refusals and fallback guide](https://platform.claude.com/docs/en/build-with-claude/refusals-and-fallback?sdk=http#naming-your-own-fallback-models) to learn more about fallback entries.

  - `output_config: optional BetaOutputConfig or null`

    Output parameters for the fallback attempt that uses this `fallbacks` entry's `model`, combined with the request's `output_config` one field at a time.

    - `format`: If you leave it out, the attempt uses the request's `format`. If you set it to `null`, the attempt runs without a format.
    - `effort`: If you leave it out, the attempt uses the request's `effort` when `model` supports that level with the attempt's `thinking`. If the request doesn't set `effort`, if `model` doesn't support the level, or if you set `effort` to `null`, the attempt runs at the default effort of `model`.
    - `task_budget`: If you leave it out, the attempt uses the request's `task_budget` when `model` accepts a task budget of that size. If the request doesn't set `task_budget`, if `model` doesn't accept it, or if you set `task_budget` to `null`, the attempt runs without a task budget.

    Set `output_config` to `null` to run the attempt without a format or a task budget, at the default effort of `model`.

    These rules apply with the `server-side-fallback-2026-07-01` beta header.

    - `effort: optional "low" or "medium" or "high" or 2 more or null`

      How much effort the model should put into its response. Higher effort levels may result in more thorough analysis but take longer.

      Valid values are `low`, `medium`, `high`, `xhigh`, or `max`.

      - `"low"`

      - `"medium"`

      - `"high"`

      - `"xhigh"`

      - `"max"`

    - `format: optional BetaJSONOutputFormat or null`

      A schema to specify Claude's output format in responses. See [structured outputs](https://platform.claude.com/docs/en/build-with-claude/structured-outputs?sdk=http)

      - `type: "json_schema"`

      - `schema: map[unknown]`

        The JSON schema of the format

    - `task_budget: optional BetaTokenTaskBudget or null`

      Configuration for token budget tracking across contexts.

      - `type: "tokens"`

        The budget type. Currently only 'tokens' is supported.

      - `total: number`

        Total token budget across all contexts in the session.

        minimum: 1024

      - `remaining: optional number or null`

        Remaining tokens in the budget. Use this to track usage across contexts when implementing compaction client-side. Defaults to total if not provided.

        minimum: 0

  - `speed: optional "standard" or "fast" or null`

    The inference speed mode for the fallback attempt that uses this `fallbacks` entry's `model`. If you leave it out, the attempt runs at `fast` speed only when the request sets `speed` to `fast` and your organization can use fast mode on `model`.

    Otherwise, or when you set this field to `null`, the attempt runs at `standard` speed.

    These rules apply with the `server-side-fallback-2026-07-01` beta header.

    - `"standard"`

    - `"fast"`

  - `thinking: optional BetaThinkingConfigEnabled or BetaThinkingConfigDisabled or BetaThinkingConfigBetweenTools or BetaThinkingConfigAdaptive or null`

    The thinking configuration for the fallback attempt that uses this `fallbacks` entry's `model`. If you leave it out, the attempt uses the request's `thinking` when `model` supports that thinking `type`.

    If you leave it out and the request's thinking `type` is `between_tools` but `model` doesn't support `between_tools`, the attempt uses `disabled` if `model` supports it. Otherwise, if `model` doesn't support the request's thinking `type`, if the request doesn't set `thinking`, or if you set this field to `null`, the attempt uses the thinking `type` that `model` uses when a request leaves out `thinking`. The request's `thinking.display` still applies where `model` allows it.

    These rules apply with the `server-side-fallback-2026-07-01` beta header.

    - `BetaThinkingConfigEnabled object`

      - `type: "enabled"`

      - `budget_tokens: number`

        Determines how many tokens Claude can use for its internal reasoning process. Larger budgets can enable more thorough analysis for complex problems, improving response quality.

        Must be ≥1024 and less than `max_tokens`.

        See [extended thinking](https://platform.claude.com/docs/en/build-with-claude/extended-thinking?sdk=http) for details.

        minimum: 1024

      - `block_binding: optional BetaThinkingBlockBinding or null`

        Controls for block binding: what happens when a thinking block this request sends back fails the conversation check. `null`, absent or an empty object means every default.

        - `prefix_mismatch_behavior: optional BetaThinkingPrefixMismatchBehavior or null`

          "error" (default) | "drop_block". What happens when a thinking block in `messages` fails the conversation check (it was created in a different conversation, or the messages before it have changed since). "error" fails the request with a 400 error. "drop_block" removes the failing blocks and the request proceeds; each removal is reported in `input_transformations`.

          - `"error"`

          - `"drop_block"`

      - `display: optional "summarized" or "omitted" or "updates" or "titles" or null`

        Controls how thinking content appears in the response. When set to `summarized`, thinking is returned normally. When set to `omitted`, thinking content is redacted but a signature is returned for multi-turn continuity. The default depends on the model; see [Controlling thinking display](https://platform.claude.com/docs/en/build-with-claude/thinking?sdk=http#controlling-thinking-display).

        - `"summarized"`

        - `"omitted"`

        - `"updates"`

        - `"titles"`

    - `BetaThinkingConfigDisabled object`

      - `type: "disabled"`

    - `BetaThinkingConfigBetweenTools object`

      - `type: "between_tools"`

    - `BetaThinkingConfigAdaptive object`

      - `type: "adaptive"`

      - `block_binding: optional BetaThinkingBlockBinding or null`

        Controls for block binding: what happens when a thinking block this request sends back fails the conversation check. `null`, absent or an empty object means every default.

      - `display: optional "summarized" or "omitted" or "updates" or "titles" or null`

        Controls how thinking content appears in the response. When set to `summarized`, thinking is returned normally. When set to `omitted`, thinking content is redacted but a signature is returned for multi-turn continuity. The default depends on the model; see [Controlling thinking display](https://platform.claude.com/docs/en/build-with-claude/thinking?sdk=http#controlling-thinking-display).

        - `"summarized"`

        - `"omitted"`

        - `"updates"`

        - `"titles"`

### Beta Fallback Refusal Trigger

- `BetaFallbackRefusalTrigger object`

  The `from` model declined for policy reasons.

  - `type: "refusal"`

    default: refusal

  - `category: "cyber" or "bio" or "frontier_llm" or 3 more or null`

    The policy category that triggered the `from` model's refusal at this hop. `null` when the refusal doesn't map to a named category. Same vocabulary as `stop_details.category`.

    - `"cyber"`

      The request could enable cyber harm, such as malware or exploit development. Benign cybersecurity work can also trigger this category.

    - `"bio"`

      The request could enable biological harm, such as dangerous lab methods. Beneficial life sciences work can also trigger this category.

    - `"frontier_llm"`

      The request may involve work that could speed up frontier AI development. Adjacent AI research work can also trigger this category.

    - `"reasoning_extraction"`

      The request asks the model to reproduce its internal reasoning in the response text. To get reasoning in a structured form instead, use [adaptive thinking](https://platform.claude.com/docs/en/build-with-claude/adaptive-thinking?sdk=http).

    - `"general_harms"`

      The request could be related to an area that was determined as harmful. Benign work might sometimes trigger this category.

    - `"cryptanalysis"`

      The request could help with research aimed at breaking widely used cryptography deployed in real-world systems, including legacy or deprecated schemes, or at solving the math problems that this cryptography relies on. Benign math and cybersecurity work can also trigger this category.

### Beta Fallbacks Param

- `BetaFallbacksParam = array of BetaFallbackParam or "default"`

  Opt-in server-side retry on one or more substitute models when the requested model declines for policy reasons. Tried in order: if the first entry also declines, the second is tried, and so on. Some models don't support fallbacks; on those models, a list of fallback models returns a 400 error. See [Server-side fallback](https://platform.claude.com/docs/en/build-with-claude/refusals-and-fallback?sdk=http#server-side-fallback). The string "default" requests the requested model's server-defined default fallback configuration. On a model that doesn't support fallbacks, the request runs on the requested model alone, so a declined request stays declined.

  - `array of BetaFallbackParam`

    - `model: Model`

      The model that will complete your prompt.

      See [models](https://docs.anthropic.com/en/docs/models-overview) for additional details and options.

      - `"claude-opus-5-6"`

        Powerful intelligence for coding, knowledge work, and long-running agents

      - `"claude-sonnet-5-6"`

        Efficient model for coding and agents

      - `"claude-fable-5-2"`

        Built for the most ambitious work in coding, enterprise workflows, and the sciences

      - `"claude-mythos-5-2"`

        Built for the most demanding cybersecurity and life sciences research, available through verification programs

      - `"claude-haiku-5-5"`

        Fastest model for high-volume, real-time tasks

      - `"claude-sonnet-5-5"`

        Efficient model for coding and agents

      - `"claude-fable-5-1"`

        Frontier intelligence for ambitious tasks across coding, scientific discovery, and enterprise workflows

      - `"claude-opus-5-5"`

        Powerful intelligence for coding, knowledge work, and long-running agents

      - `"claude-mythos-5-1"`

        Our most capable model for cybersecurity and biology research, available through trusted access programs

      - `"claude-sonnet-5"`

        Efficient model for coding and agents

      - `"claude-fable-5"`

        Next generation of intelligence for the hardest knowledge work and coding problems

      - `"claude-mythos-5"`

        Most capable model for cybersecurity and biology research

      - `"claude-opus-5"`

        Powerful intelligence for long-running agents and coding

      - `"claude-opus-4-8"`

        Powerful intelligence for long-running agents and coding

      - `"claude-opus-4-7"`

        Powerful intelligence for long-running agents and coding

      - `"claude-opus-4-6"`

        Powerful intelligence for long-running agents and coding

      - `"claude-sonnet-4-6"`

        Best combination of speed and intelligence

      - `"claude-haiku-4-5"`

      - `"claude-haiku-4-5-20251001"`

      - `"claude-opus-4-5"`

        **Deprecated**: Will reach end-of-life on January 22, 2027. Please migrate to claude-opus-5-5. Visit https://docs.anthropic.com/en/docs/resources/model-deprecations for more information.

        Powerful intelligence for long-running agents and coding

      - `"claude-opus-4-5-20251101"`

        **Deprecated**: Will reach end-of-life on January 22, 2027. Please migrate to claude-opus-5-5. Visit https://docs.anthropic.com/en/docs/resources/model-deprecations for more information.

        Powerful intelligence for long-running agents and coding

      - `string`

    - `max_tokens: optional number or null`

      The `max_tokens` for the fallback attempt that uses this `fallbacks` entry's `model`, in place of the request's `max_tokens`. If you leave it out or set it to `null`, the attempt uses the request's `max_tokens`.

      See the [refusals and fallback guide](https://platform.claude.com/docs/en/build-with-claude/refusals-and-fallback?sdk=http#naming-your-own-fallback-models) to learn more about fallback entries.

    - `output_config: optional BetaOutputConfig or null`

      Output parameters for the fallback attempt that uses this `fallbacks` entry's `model`, combined with the request's `output_config` one field at a time.

      - `format`: If you leave it out, the attempt uses the request's `format`. If you set it to `null`, the attempt runs without a format.
      - `effort`: If you leave it out, the attempt uses the request's `effort` when `model` supports that level with the attempt's `thinking`. If the request doesn't set `effort`, if `model` doesn't support the level, or if you set `effort` to `null`, the attempt runs at the default effort of `model`.
      - `task_budget`: If you leave it out, the attempt uses the request's `task_budget` when `model` accepts a task budget of that size. If the request doesn't set `task_budget`, if `model` doesn't accept it, or if you set `task_budget` to `null`, the attempt runs without a task budget.

      Set `output_config` to `null` to run the attempt without a format or a task budget, at the default effort of `model`.

      These rules apply with the `server-side-fallback-2026-07-01` beta header.

      - `effort: optional "low" or "medium" or "high" or 2 more or null`

        How much effort the model should put into its response. Higher effort levels may result in more thorough analysis but take longer.

        Valid values are `low`, `medium`, `high`, `xhigh`, or `max`.

        - `"low"`

        - `"medium"`

        - `"high"`

        - `"xhigh"`

        - `"max"`

      - `format: optional BetaJSONOutputFormat or null`

        A schema to specify Claude's output format in responses. See [structured outputs](https://platform.claude.com/docs/en/build-with-claude/structured-outputs?sdk=http)

        - `type: "json_schema"`

        - `schema: map[unknown]`

          The JSON schema of the format

      - `task_budget: optional BetaTokenTaskBudget or null`

        Configuration for token budget tracking across contexts.

        - `type: "tokens"`

          The budget type. Currently only 'tokens' is supported.

        - `total: number`

          Total token budget across all contexts in the session.

          minimum: 1024

        - `remaining: optional number or null`

          Remaining tokens in the budget. Use this to track usage across contexts when implementing compaction client-side. Defaults to total if not provided.

          minimum: 0

    - `speed: optional "standard" or "fast" or null`

      The inference speed mode for the fallback attempt that uses this `fallbacks` entry's `model`. If you leave it out, the attempt runs at `fast` speed only when the request sets `speed` to `fast` and your organization can use fast mode on `model`.

      Otherwise, or when you set this field to `null`, the attempt runs at `standard` speed.

      These rules apply with the `server-side-fallback-2026-07-01` beta header.

      - `"standard"`

      - `"fast"`

    - `thinking: optional BetaThinkingConfigEnabled or BetaThinkingConfigDisabled or BetaThinkingConfigBetweenTools or BetaThinkingConfigAdaptive or null`

      The thinking configuration for the fallback attempt that uses this `fallbacks` entry's `model`. If you leave it out, the attempt uses the request's `thinking` when `model` supports that thinking `type`.

      If you leave it out and the request's thinking `type` is `between_tools` but `model` doesn't support `between_tools`, the attempt uses `disabled` if `model` supports it. Otherwise, if `model` doesn't support the request's thinking `type`, if the request doesn't set `thinking`, or if you set this field to `null`, the attempt uses the thinking `type` that `model` uses when a request leaves out `thinking`. The request's `thinking.display` still applies where `model` allows it.

      These rules apply with the `server-side-fallback-2026-07-01` beta header.

      - `BetaThinkingConfigEnabled object`

        - `type: "enabled"`

        - `budget_tokens: number`

          Determines how many tokens Claude can use for its internal reasoning process. Larger budgets can enable more thorough analysis for complex problems, improving response quality.

          Must be ≥1024 and less than `max_tokens`.

          See [extended thinking](https://platform.claude.com/docs/en/build-with-claude/extended-thinking?sdk=http) for details.

          minimum: 1024

        - `block_binding: optional BetaThinkingBlockBinding or null`

          Controls for block binding: what happens when a thinking block this request sends back fails the conversation check. `null`, absent or an empty object means every default.

          - `prefix_mismatch_behavior: optional BetaThinkingPrefixMismatchBehavior or null`

            "error" (default) | "drop_block". What happens when a thinking block in `messages` fails the conversation check (it was created in a different conversation, or the messages before it have changed since). "error" fails the request with a 400 error. "drop_block" removes the failing blocks and the request proceeds; each removal is reported in `input_transformations`.

            - `"error"`

            - `"drop_block"`

        - `display: optional "summarized" or "omitted" or "updates" or "titles" or null`

          Controls how thinking content appears in the response. When set to `summarized`, thinking is returned normally. When set to `omitted`, thinking content is redacted but a signature is returned for multi-turn continuity. The default depends on the model; see [Controlling thinking display](https://platform.claude.com/docs/en/build-with-claude/thinking?sdk=http#controlling-thinking-display).

          - `"summarized"`

          - `"omitted"`

          - `"updates"`

          - `"titles"`

      - `BetaThinkingConfigDisabled object`

        - `type: "disabled"`

      - `BetaThinkingConfigBetweenTools object`

        - `type: "between_tools"`

      - `BetaThinkingConfigAdaptive object`

        - `type: "adaptive"`

        - `block_binding: optional BetaThinkingBlockBinding or null`

          Controls for block binding: what happens when a thinking block this request sends back fails the conversation check. `null`, absent or an empty object means every default.

        - `display: optional "summarized" or "omitted" or "updates" or "titles" or null`

          Controls how thinking content appears in the response. When set to `summarized`, thinking is returned normally. When set to `omitted`, thinking content is redacted but a signature is returned for multi-turn continuity. The default depends on the model; see [Controlling thinking display](https://platform.claude.com/docs/en/build-with-claude/thinking?sdk=http#controlling-thinking-display).

          - `"summarized"`

          - `"omitted"`

          - `"updates"`

          - `"titles"`

  - `"default"`

### Beta File Document Source

- `BetaFileDocumentSource object`

  - `type: "file"`

  - `file_id: string`

### Beta File Image Source

- `BetaFileImageSource object`

  - `type: "file"`

  - `file_id: string`

### Beta Image Block Param

- `BetaImageBlockParam object`

  - `type: "image"`

  - `source: BetaBase64ImageSource or BetaURLImageSource or BetaFileImageSource`

    - `BetaBase64ImageSource object`

      - `type: "base64"`

      - `data: string`

        format: byte

      - `media_type: "image/jpeg" or "image/png" or "image/gif" or "image/webp"`

        - `"image/jpeg"`

        - `"image/png"`

        - `"image/gif"`

        - `"image/webp"`

    - `BetaURLImageSource object`

      - `type: "url"`

      - `url: string`

    - `BetaFileImageSource object`

      - `type: "file"`

      - `file_id: string`

  - `cache_control: optional BetaCacheControlEphemeral or null`

    Create a cache control breakpoint at this content block.

    - `type: "ephemeral"`

    - `ttl: optional "5m" or "1h"`

      The time-to-live for the cache control breakpoint.

      This may be one the following values:

      - `5m`: 5 minutes
      - `1h`: 1 hour

      Defaults to `5m`. See [prompt caching pricing](https://platform.claude.com/docs/en/build-with-claude/prompt-caching?sdk=http) for details.

      - `"5m"`

      - `"1h"`

  - `transformations: optional BetaImageTransformationsParam or null`

    Configures the transformations the server applies to this image before the model observes it. Each key names a condition the server transforms images for; its value selects the transformation applied. Omitted keys keep their default behavior, and an empty object is equivalent to omitting the field.

    - `oversized_image: optional "downsize" or "error"`

      What the server does when this image exceeds the model's maximum image size. `"downsize"` (the default) scales the image down to fit, which changes the dimensions the model observes without telling you. `"error"` instead rejects the request with a 400 error naming the image's dimensions and the largest dimensions that fit, so you can scale the image deliberately — your image is never silently scaled down.

      - `"downsize"`

      - `"error"`

### Beta Image Transformations Param

- `BetaImageTransformationsParam object`

  Configures the transformations the server applies to this image before the model observes it. Each key names a condition the server transforms images for; its value selects the transformation applied. Omitted keys keep their default behavior, and an empty object is equivalent to omitting the field.

  - `oversized_image: optional "downsize" or "error"`

    What the server does when this image exceeds the model's maximum image size. `"downsize"` (the default) scales the image down to fit, which changes the dimensions the model observes without telling you. `"error"` instead rejects the request with a 400 error naming the image's dimensions and the largest dimensions that fit, so you can scale the image deliberately — your image is never silently scaled down.

    - `"downsize"`

    - `"error"`

### Beta Incomplete Content Block

- `BetaIncompleteContentBlock = BetaIncompleteTextBlock or BetaIncompleteThinkingBlock or BetaIncompleteToolUseBlock or 2 more`

  - `BetaIncompleteTextBlock object`

    - `type: "incomplete_text"`

      default: incomplete_text

    - `citations: array of BetaTextCitation or null`

      - `BetaCitationCharLocation object`

        - `type: "char_location"`

          default: char_location

        - `cited_text: string`

        - `document_index: number`

          minimum: 0

        - `document_title: string or null`

        - `end_char_index: number`

        - `file_id: string or null`

        - `start_char_index: number`

          minimum: 0

      - `BetaCitationPageLocation object`

        - `type: "page_location"`

          default: page_location

        - `cited_text: string`

        - `document_index: number`

          minimum: 0

        - `document_title: string or null`

        - `end_page_number: number`

        - `file_id: string or null`

        - `start_page_number: number`

          minimum: 1

      - `BetaCitationContentBlockLocation object`

        - `type: "content_block_location"`

          default: content_block_location

        - `cited_text: string`

          The full text of the cited block range, concatenated.

          Always equals the contents of `content[start_block_index:end_block_index]` joined together. The text block is the minimal citable unit; this field is never a substring of a single block. Not counted toward output tokens, and not counted toward input tokens when sent back in subsequent turns.

        - `document_index: number`

          minimum: 0

        - `document_title: string or null`

        - `end_block_index: number`

          Exclusive 0-based end index of the cited block range in the source's `content` array.

          Always greater than `start_block_index`; a single-block citation has `end_block_index = start_block_index + 1`.

        - `file_id: string or null`

        - `start_block_index: number`

          0-based index of the first cited block in the source's `content` array.

          minimum: 0

      - `BetaCitationsWebSearchResultLocation object`

        - `type: "web_search_result_location"`

          default: web_search_result_location

        - `cited_text: string`

        - `encrypted_index: string`

        - `title: string or null`

          maxLength: 512

        - `url: string`

      - `BetaCitationSearchResultLocation object`

        - `type: "search_result_location"`

          default: search_result_location

        - `cited_text: string`

          The full text of the cited block range, concatenated.

          Always equals the contents of `content[start_block_index:end_block_index]` joined together. The text block is the minimal citable unit; this field is never a substring of a single block. Not counted toward output tokens, and not counted toward input tokens when sent back in subsequent turns.

        - `end_block_index: number`

          Exclusive 0-based end index of the cited block range in the source's `content` array.

          Always greater than `start_block_index`; a single-block citation has `end_block_index = start_block_index + 1`.

        - `search_result_index: number`

          0-based index of the cited search result among all `search_result` content blocks in the request, in the order they appear across messages and tool results.

          Counted separately from `document_index`; server-side web search results are not included in this count.

          minimum: 0

        - `source: string`

        - `start_block_index: number`

          0-based index of the first cited block in the source's `content` array.

          minimum: 0

        - `title: string or null`

    - `text: string`

  - `BetaIncompleteThinkingBlock object`

    - `type: "incomplete_thinking"`

      default: incomplete_thinking

    - `thinking: string`

  - `BetaIncompleteToolUseBlock object`

    - `type: "incomplete_tool_use"`

      default: incomplete_tool_use

    - `name: string`

    - `partial_json: string`

      The input so far. It can be empty, and it can be invalid JSON.

    - `tool_use_id: string`

    - `toolset_name: string or null`

    - `caller: optional BetaToolUseCaller`

      Which party invoked the tool call: the model directly, or a server tool on its behalf.

      - `BetaDirectCaller object`

        Tool invocation directly from the model.

        - `type: "direct"`

      - `BetaServerToolCaller object`

        Tool invocation generated by a server-side tool.

        - `type: "code_execution_20250825"`

        - `tool_id: string`

          pattern: ^srvtoolu_[a-zA-Z0-9_]+$

      - `BetaServerToolCaller20260120 object`

        - `type: "code_execution_20260120"`

        - `tool_id: string`

          pattern: ^srvtoolu_[a-zA-Z0-9_]+$

  - `BetaIncompleteServerToolUseBlock object`

    - `type: "incomplete_server_tool_use"`

      default: incomplete_server_tool_use

    - `name: string`

    - `partial_json: string`

      The input so far. It can be empty, and it can be invalid JSON.

    - `tool_use_id: string`

    - `caller: optional BetaToolUseCaller`

      Which party invoked the tool call: the model directly, or a server tool on its behalf.

  - `BetaIncompleteMCPToolUseBlock object`

    - `type: "incomplete_mcp_tool_use"`

      default: incomplete_mcp_tool_use

    - `name: string`

    - `partial_json: string`

      The input so far. It can be empty, and it can be invalid JSON.

    - `server_name: string`

    - `tool_use_id: string`

### Beta Incomplete MCP Tool Use Block

- `BetaIncompleteMCPToolUseBlock object`

  - `type: "incomplete_mcp_tool_use"`

    default: incomplete_mcp_tool_use

  - `name: string`

  - `partial_json: string`

    The input so far. It can be empty, and it can be invalid JSON.

  - `server_name: string`

  - `tool_use_id: string`

### Beta Incomplete Server Tool Use Block

- `BetaIncompleteServerToolUseBlock object`

  - `type: "incomplete_server_tool_use"`

    default: incomplete_server_tool_use

  - `name: string`

  - `partial_json: string`

    The input so far. It can be empty, and it can be invalid JSON.

  - `tool_use_id: string`

  - `caller: optional BetaToolUseCaller`

    Which party invoked the tool call: the model directly, or a server tool on its behalf.

    - `BetaDirectCaller object`

      Tool invocation directly from the model.

      - `type: "direct"`

    - `BetaServerToolCaller object`

      Tool invocation generated by a server-side tool.

      - `type: "code_execution_20250825"`

      - `tool_id: string`

        pattern: ^srvtoolu_[a-zA-Z0-9_]+$

    - `BetaServerToolCaller20260120 object`

      - `type: "code_execution_20260120"`

      - `tool_id: string`

        pattern: ^srvtoolu_[a-zA-Z0-9_]+$

### Beta Incomplete Text Block

- `BetaIncompleteTextBlock object`

  - `type: "incomplete_text"`

    default: incomplete_text

  - `citations: array of BetaTextCitation or null`

    - `BetaCitationCharLocation object`

      - `type: "char_location"`

        default: char_location

      - `cited_text: string`

      - `document_index: number`

        minimum: 0

      - `document_title: string or null`

      - `end_char_index: number`

      - `file_id: string or null`

      - `start_char_index: number`

        minimum: 0

    - `BetaCitationPageLocation object`

      - `type: "page_location"`

        default: page_location

      - `cited_text: string`

      - `document_index: number`

        minimum: 0

      - `document_title: string or null`

      - `end_page_number: number`

      - `file_id: string or null`

      - `start_page_number: number`

        minimum: 1

    - `BetaCitationContentBlockLocation object`

      - `type: "content_block_location"`

        default: content_block_location

      - `cited_text: string`

        The full text of the cited block range, concatenated.

        Always equals the contents of `content[start_block_index:end_block_index]` joined together. The text block is the minimal citable unit; this field is never a substring of a single block. Not counted toward output tokens, and not counted toward input tokens when sent back in subsequent turns.

      - `document_index: number`

        minimum: 0

      - `document_title: string or null`

      - `end_block_index: number`

        Exclusive 0-based end index of the cited block range in the source's `content` array.

        Always greater than `start_block_index`; a single-block citation has `end_block_index = start_block_index + 1`.

      - `file_id: string or null`

      - `start_block_index: number`

        0-based index of the first cited block in the source's `content` array.

        minimum: 0

    - `BetaCitationsWebSearchResultLocation object`

      - `type: "web_search_result_location"`

        default: web_search_result_location

      - `cited_text: string`

      - `encrypted_index: string`

      - `title: string or null`

        maxLength: 512

      - `url: string`

    - `BetaCitationSearchResultLocation object`

      - `type: "search_result_location"`

        default: search_result_location

      - `cited_text: string`

        The full text of the cited block range, concatenated.

        Always equals the contents of `content[start_block_index:end_block_index]` joined together. The text block is the minimal citable unit; this field is never a substring of a single block. Not counted toward output tokens, and not counted toward input tokens when sent back in subsequent turns.

      - `end_block_index: number`

        Exclusive 0-based end index of the cited block range in the source's `content` array.

        Always greater than `start_block_index`; a single-block citation has `end_block_index = start_block_index + 1`.

      - `search_result_index: number`

        0-based index of the cited search result among all `search_result` content blocks in the request, in the order they appear across messages and tool results.

        Counted separately from `document_index`; server-side web search results are not included in this count.

        minimum: 0

      - `source: string`

      - `start_block_index: number`

        0-based index of the first cited block in the source's `content` array.

        minimum: 0

      - `title: string or null`

  - `text: string`

### Beta Incomplete Thinking Block

- `BetaIncompleteThinkingBlock object`

  - `type: "incomplete_thinking"`

    default: incomplete_thinking

  - `thinking: string`

### Beta Incomplete Tool Use Block

- `BetaIncompleteToolUseBlock object`

  - `type: "incomplete_tool_use"`

    default: incomplete_tool_use

  - `name: string`

  - `partial_json: string`

    The input so far. It can be empty, and it can be invalid JSON.

  - `tool_use_id: string`

  - `toolset_name: string or null`

  - `caller: optional BetaToolUseCaller`

    Which party invoked the tool call: the model directly, or a server tool on its behalf.

    - `BetaDirectCaller object`

      Tool invocation directly from the model.

      - `type: "direct"`

    - `BetaServerToolCaller object`

      Tool invocation generated by a server-side tool.

      - `type: "code_execution_20250825"`

      - `tool_id: string`

        pattern: ^srvtoolu_[a-zA-Z0-9_]+$

    - `BetaServerToolCaller20260120 object`

      - `type: "code_execution_20260120"`

      - `tool_id: string`

        pattern: ^srvtoolu_[a-zA-Z0-9_]+$

### Beta Input JSON Delta

- `BetaInputJSONDelta object`

  - `type: "input_json_delta"`

    default: input_json_delta

  - `partial_json: string`

### Beta Input Tokens Clear At Least

- `BetaInputTokensClearAtLeast object`

  - `type: "input_tokens"`

  - `value: number`

    minimum: 0

### Beta Input Tokens Trigger

- `BetaInputTokensTrigger object`

  - `type: "input_tokens"`

  - `value: number`

    minimum: 1

### Beta Input Transformation

- `BetaInputTransformation = BetaThinkingDroppedInputTransformation or BetaThinkingMismatchAllowedInputTransformation`

  One entry of `input_transformations`: either a change the API made to the
  request's input before showing it to the model, or a block that failed a
  binding check and was still shown to the model unchanged. The `type` field
  says which.

  - `BetaThinkingDroppedInputTransformation object`

    - `type: "thinking_dropped"`

      Always `thinking_dropped` for this entry type.

      default: thinking_dropped

    - `path: string`

      Where the removed block was in your request, as `messages.{i}.content.{j}`:
      `i` indexes the `messages` array you sent and `j` that message's `content`
      array — the same form error messages use.

    - `reason: "model_binding_mismatch" or "prefix_binding_mismatch" or "organization_binding_mismatch" or "end_user_binding_mismatch"`

      Which binding check removed the block: `model_binding_mismatch` — it was
      created by a model whose reasoning the requested model may not read;
      `prefix_binding_mismatch` — the conversation before it differs from the
      conversation it was created in (the rest of that turn's consecutive thinking
      blocks are removed with it, each with this reason);
      `organization_binding_mismatch` — it was created under a different
      organization (an Anthropic organization, AWS account or Google Cloud project)
      and this organization is not one of its additional organizations;
      `end_user_binding_mismatch` — it was created for a different end user, or
      was removed by the consumer-organization binding. A block that would fail
      several checks reports one reason, in this order of precedence:
      `organization_binding_mismatch`, `end_user_binding_mismatch`,
      `model_binding_mismatch`, `prefix_binding_mismatch`.

      - `"model_binding_mismatch"`

      - `"prefix_binding_mismatch"`

      - `"organization_binding_mismatch"`

      - `"end_user_binding_mismatch"`

  - `BetaThinkingMismatchAllowedInputTransformation object`

    - `type: "thinking_mismatch_allowed"`

      Always `thinking_mismatch_allowed` for this entry type.

      default: thinking_mismatch_allowed

    - `path: string`

      Where the block is in your request, as `messages.{i}.content.{j}`:
      `i` indexes the `messages` array you sent and `j` that message's `content`
      array — the same form error messages use.

    - `reason: "model_binding_mismatch" or "prefix_binding_mismatch" or "organization_binding_mismatch" or "end_user_binding_mismatch"`

      Which binding check the block failed; the block was shown to the model all
      the same. Always `prefix_binding_mismatch` today — the conversation before
      the block differs from the conversation it was created in, or the block
      carries no record of one on a model that requires it. Were the check
      enforced for this request, the block would have been removed or the request
      rejected (`thinking.block_binding.prefix_mismatch_behavior`). A removal also
      takes the rest of that turn's consecutive thinking blocks, whereas here each
      block is checked on its own, so `thinking_mismatch_allowed` entries are a
      lower bound on what enforcement would remove.

      - `"model_binding_mismatch"`

      - `"prefix_binding_mismatch"`

      - `"organization_binding_mismatch"`

      - `"end_user_binding_mismatch"`

### Beta Iterations Usage

- `BetaIterationsUsage = array of BetaMessageIterationUsage or BetaCompactionIterationUsage or BetaAdvisorMessageIterationUsage or BetaFallbackMessageIterationUsage`

  Per-iteration token usage breakdown.

  Each entry represents one sampling iteration, with its own input/output token counts and cache statistics, discriminated by `type`. For `message` entries (model sampling iterations, such as the turns of a server-side tool use loop), this allows you to:

  - Calculate the context window size from the last `message` entry
  - Understand token accumulation across server-side tool use loops

  A `compaction` entry reports the token usage of the compaction operation itself — the server-side request that summarizes the context being closed — NOT the size of the context that was compacted away, and its token counts can be much smaller than that closed context (for example, a compaction that closes a ~200k-token context can report only a few thousand tokens). Do not derive the context window size from a `compaction` entry, even when it is the last entry. A `compaction` entry's tokens are not included in the top-level `usage` fields. When an input-token trigger is in effect (the default — 150,000 tokens unless configured otherwise), each `compaction` entry closes a context that had reached at least that threshold, though the context can exceed it by the final iteration's output and tool results.

  - `BetaMessageIterationUsage object`

    Token usage for a sampling iteration.

    - `type: "message"`

      Usage for a sampling iteration

      default: message

    - `cache_creation: BetaCacheCreation or null`

      Breakdown of cached tokens by TTL

      - `ephemeral_1h_input_tokens: number`

        The number of input tokens used to create the 1 hour cache entry.

        default: 0, minimum: 0

      - `ephemeral_5m_input_tokens: number`

        The number of input tokens used to create the 5 minute cache entry.

        default: 0, minimum: 0

    - `cache_creation_input_tokens: number`

      The number of input tokens used to create the cache entry.

      default: 0, minimum: 0

    - `cache_read_input_tokens: number`

      The number of input tokens read from the cache.

      default: 0, minimum: 0

    - `input_tokens: number`

      The number of input tokens which were used.

      minimum: 0

    - `model: Model or null`

      The model that will complete your prompt.

      See [models](https://docs.anthropic.com/en/docs/models-overview) for additional details and options.

      - `"claude-opus-5-6"`

        Powerful intelligence for coding, knowledge work, and long-running agents

      - `"claude-sonnet-5-6"`

        Efficient model for coding and agents

      - `"claude-fable-5-2"`

        Built for the most ambitious work in coding, enterprise workflows, and the sciences

      - `"claude-mythos-5-2"`

        Built for the most demanding cybersecurity and life sciences research, available through verification programs

      - `"claude-haiku-5-5"`

        Fastest model for high-volume, real-time tasks

      - `"claude-sonnet-5-5"`

        Efficient model for coding and agents

      - `"claude-fable-5-1"`

        Frontier intelligence for ambitious tasks across coding, scientific discovery, and enterprise workflows

      - `"claude-opus-5-5"`

        Powerful intelligence for coding, knowledge work, and long-running agents

      - `"claude-mythos-5-1"`

        Our most capable model for cybersecurity and biology research, available through trusted access programs

      - `"claude-sonnet-5"`

        Efficient model for coding and agents

      - `"claude-fable-5"`

        Next generation of intelligence for the hardest knowledge work and coding problems

      - `"claude-mythos-5"`

        Most capable model for cybersecurity and biology research

      - `"claude-opus-5"`

        Powerful intelligence for long-running agents and coding

      - `"claude-opus-4-8"`

        Powerful intelligence for long-running agents and coding

      - `"claude-opus-4-7"`

        Powerful intelligence for long-running agents and coding

      - `"claude-opus-4-6"`

        Powerful intelligence for long-running agents and coding

      - `"claude-sonnet-4-6"`

        Best combination of speed and intelligence

      - `"claude-haiku-4-5"`

      - `"claude-haiku-4-5-20251001"`

      - `"claude-opus-4-5"`

        **Deprecated**: Will reach end-of-life on January 22, 2027. Please migrate to claude-opus-5-5. Visit https://docs.anthropic.com/en/docs/resources/model-deprecations for more information.

        Powerful intelligence for long-running agents and coding

      - `"claude-opus-4-5-20251101"`

        **Deprecated**: Will reach end-of-life on January 22, 2027. Please migrate to claude-opus-5-5. Visit https://docs.anthropic.com/en/docs/resources/model-deprecations for more information.

        Powerful intelligence for long-running agents and coding

      - `string`

    - `output_tokens: number`

      The number of output tokens which were used.

      minimum: 0

  - `BetaCompactionIterationUsage object`

    Token usage for a compaction iteration.

    - `type: "compaction"`

      Usage for a compaction iteration

      default: compaction

    - `cache_creation: BetaCacheCreation or null`

      Breakdown of cached tokens by TTL

    - `cache_creation_input_tokens: number`

      The number of input tokens used to create the cache entry.

      default: 0, minimum: 0

    - `cache_read_input_tokens: number`

      The number of input tokens read from the cache.

      default: 0, minimum: 0

    - `input_tokens: number`

      The number of input tokens which were used.

      minimum: 0

    - `output_tokens: number`

      The number of output tokens which were used.

      minimum: 0

  - `BetaAdvisorMessageIterationUsage object`

    Token usage for an advisor sub-inference iteration.

    - `type: "advisor_message"`

      Usage for an advisor sub-inference iteration

      default: advisor_message

    - `cache_creation: BetaCacheCreation or null`

      Breakdown of cached tokens by TTL

    - `cache_creation_input_tokens: number`

      The number of input tokens used to create the cache entry.

      default: 0, minimum: 0

    - `cache_read_input_tokens: number`

      The number of input tokens read from the cache.

      default: 0, minimum: 0

    - `input_tokens: number`

      The number of input tokens which were used.

      minimum: 0

    - `model: Model`

      The model that will complete your prompt.

      See [models](https://docs.anthropic.com/en/docs/models-overview) for additional details and options.

    - `output_tokens: number`

      The number of output tokens which were used.

      minimum: 0

  - `BetaFallbackMessageIterationUsage object`

    Token usage for the fallback-model attempt of a server-side fallback request.

    The terminal entry of a fallback-served turn: when a fallback hop's
    output is the returned message, the entry for the iteration that
    completed it carries this type in place of `message`. A declined hop
    and the serving hop's earlier tool-loop iterations produce `message`
    entries. Whether a fallback model served the response is signalled by
    the presence of this entry in `usage.iterations`.

    - `type: "fallback_message"`

      Usage for the fallback-model attempt that served the response

      default: fallback_message

    - `cache_creation: BetaCacheCreation or null`

      Breakdown of cached tokens by TTL

    - `cache_creation_input_tokens: number`

      The number of input tokens used to create the cache entry.

      default: 0, minimum: 0

    - `cache_read_input_tokens: number`

      The number of input tokens read from the cache.

      default: 0, minimum: 0

    - `input_tokens: number`

      The number of input tokens which were used.

      minimum: 0

    - `model: Model`

      The model that will complete your prompt.

      See [models](https://docs.anthropic.com/en/docs/models-overview) for additional details and options.

    - `output_tokens: number`

      The number of output tokens which were used.

      minimum: 0

### Beta JSON Output Format

- `BetaJSONOutputFormat object`

  - `type: "json_schema"`

  - `schema: map[unknown]`

    The JSON schema of the format

### Beta Max Tokens Stop Details

- `BetaMaxTokensStopDetails object`

  The response reached `max_tokens`.

  - `type: "max_tokens"`

    default: max_tokens

  - `resumption: BetaStopDetailsResumption`

    Whether this stop has a token.

    - `BetaResumptionAvailable object`

      This stop has a token.

      - `type: "available"`

        default: available

      - `token: string`

        Opaque token that continues the turn. Send the request again with the response's content at the end of `messages` in an `assistant` message, and `resumption` set to `{"type": "enabled", "token": "..."}`, using this value as the token.

        Store the token and send it back unchanged, within 24 hours. It can be far larger than the rest of the response, and its size and encoding can change.

    - `BetaResumptionUnavailable object`

      This stop has no token.

      - `type: "unavailable"`

        default: unavailable

### Beta MCP Tool

- `BetaMCPTool object`

  A tool as an MCP server lists it: its name on that server, its
  description, and its input schema.

  - `input_schema: map[unknown]`

  - `name: string`

  - `description: optional string`

### Beta MCP Tool Config

- `BetaMCPToolConfig object`

  Configuration for a specific tool in an MCP toolset.

  - `defer_loading: optional boolean`

  - `enabled: optional boolean`

### Beta MCP Tool Default Config

- `BetaMCPToolDefaultConfig object`

  Default configuration for tools in an MCP toolset.

  - `defer_loading: optional boolean`

  - `enabled: optional boolean`

### Beta MCP Tool Listing Block

- `BetaMCPToolListingBlock object`

  The tool listing the server fetched from an MCP server while producing
  this response. Send the assistant message back unchanged, this block
  included, so later requests use this listing instead of asking the MCP
  server again.

  - `type: "mcp_tool_listing"`

    default: mcp_tool_listing

  - `mcp_server_name: string`

  - `tools: array of BetaMCPTool`

    - `input_schema: map[unknown]`

    - `name: string`

    - `description: optional string`

### Beta MCP Tool Listing Block Param

- `BetaMCPToolListingBlockParam object`

  The tool listing an MCP server returned while an earlier response was
  produced, as that response carried it. Send the assistant message back
  unchanged, this block included, and the server uses this listing for the
  matching `mcp_toolset` instead of asking the MCP server again.

  - `type: "mcp_tool_listing"`

  - `mcp_server_name: string`

    The name of the MCP server this listing came from, as `mcp_servers` declares it.

    minLength: 1, maxLength: 255

  - `tools: array of BetaMCPToolParam`

    The server's tools, exactly as the response listed them.

    - `input_schema: map[unknown]`

      The tool's input schema as the MCP server lists it, verbatim.

    - `name: string`

      The tool's name as the MCP server lists it (not prefixed with the server name).

      minLength: 1

    - `description: optional string or null`

      The tool's description as the MCP server lists it.

### Beta MCP Tool Param

- `BetaMCPToolParam object`

  A tool as an MCP server lists it: its name on that server, its
  description, and its input schema.

  - `input_schema: map[unknown]`

    The tool's input schema as the MCP server lists it, verbatim.

  - `name: string`

    The tool's name as the MCP server lists it (not prefixed with the server name).

    minLength: 1

  - `description: optional string or null`

    The tool's description as the MCP server lists it.

### Beta MCP Tool Result Block

- `BetaMCPToolResultBlock object`

  - `type: "mcp_tool_result"`

    default: mcp_tool_result

  - `content: string or array of BetaMCPToolResultContent`

    - `string`

    - `BetaMCPToolResultBlockContent = array of BetaMCPToolResultContent`

      - `BetaTextBlock object`

        - `type: "text"`

          default: text

        - `citations: array of BetaTextCitation or null`

          Citations supporting the text block.

          The type of citation returned will depend on the type of document being cited. Citing a PDF results in `page_location`, plain text results in `char_location`, and content document results in `content_block_location`.

          - `BetaCitationCharLocation object`

            - `type: "char_location"`

              default: char_location

            - `cited_text: string`

            - `document_index: number`

              minimum: 0

            - `document_title: string or null`

            - `end_char_index: number`

            - `file_id: string or null`

            - `start_char_index: number`

              minimum: 0

          - `BetaCitationPageLocation object`

            - `type: "page_location"`

              default: page_location

            - `cited_text: string`

            - `document_index: number`

              minimum: 0

            - `document_title: string or null`

            - `end_page_number: number`

            - `file_id: string or null`

            - `start_page_number: number`

              minimum: 1

          - `BetaCitationContentBlockLocation object`

            - `type: "content_block_location"`

              default: content_block_location

            - `cited_text: string`

              The full text of the cited block range, concatenated.

              Always equals the contents of `content[start_block_index:end_block_index]` joined together. The text block is the minimal citable unit; this field is never a substring of a single block. Not counted toward output tokens, and not counted toward input tokens when sent back in subsequent turns.

            - `document_index: number`

              minimum: 0

            - `document_title: string or null`

            - `end_block_index: number`

              Exclusive 0-based end index of the cited block range in the source's `content` array.

              Always greater than `start_block_index`; a single-block citation has `end_block_index = start_block_index + 1`.

            - `file_id: string or null`

            - `start_block_index: number`

              0-based index of the first cited block in the source's `content` array.

              minimum: 0

          - `BetaCitationsWebSearchResultLocation object`

            - `type: "web_search_result_location"`

              default: web_search_result_location

            - `cited_text: string`

            - `encrypted_index: string`

            - `title: string or null`

              maxLength: 512

            - `url: string`

          - `BetaCitationSearchResultLocation object`

            - `type: "search_result_location"`

              default: search_result_location

            - `cited_text: string`

              The full text of the cited block range, concatenated.

              Always equals the contents of `content[start_block_index:end_block_index]` joined together. The text block is the minimal citable unit; this field is never a substring of a single block. Not counted toward output tokens, and not counted toward input tokens when sent back in subsequent turns.

            - `end_block_index: number`

              Exclusive 0-based end index of the cited block range in the source's `content` array.

              Always greater than `start_block_index`; a single-block citation has `end_block_index = start_block_index + 1`.

            - `search_result_index: number`

              0-based index of the cited search result among all `search_result` content blocks in the request, in the order they appear across messages and tool results.

              Counted separately from `document_index`; server-side web search results are not included in this count.

              minimum: 0

            - `source: string`

            - `start_block_index: number`

              0-based index of the first cited block in the source's `content` array.

              minimum: 0

            - `title: string or null`

        - `text: string`

      - `BetaMCPToolResultImageBlock object`

        An image that an MCP tool returned. A `text` block takes the place of an image that is left out.

        - `type: "image"`

          default: image

        - `source: BetaBase64ImageSource`

          The image's media type and base64 data.

          - `BetaBase64ImageSource object`

            - `type: "base64"`

            - `data: string`

              format: byte

            - `media_type: "image/jpeg" or "image/png" or "image/gif" or "image/webp"`

              - `"image/jpeg"`

              - `"image/png"`

              - `"image/gif"`

              - `"image/webp"`

  - `is_error: boolean`

    default: false

  - `tool_use_id: string`

    pattern: ^[a-zA-Z0-9_-]+$

### Beta MCP Tool Result Content

- `BetaMCPToolResultContent = BetaTextBlock or BetaMCPToolResultImageBlock`

  - `BetaTextBlock object`

    - `type: "text"`

      default: text

    - `citations: array of BetaTextCitation or null`

      Citations supporting the text block.

      The type of citation returned will depend on the type of document being cited. Citing a PDF results in `page_location`, plain text results in `char_location`, and content document results in `content_block_location`.

      - `BetaCitationCharLocation object`

        - `type: "char_location"`

          default: char_location

        - `cited_text: string`

        - `document_index: number`

          minimum: 0

        - `document_title: string or null`

        - `end_char_index: number`

        - `file_id: string or null`

        - `start_char_index: number`

          minimum: 0

      - `BetaCitationPageLocation object`

        - `type: "page_location"`

          default: page_location

        - `cited_text: string`

        - `document_index: number`

          minimum: 0

        - `document_title: string or null`

        - `end_page_number: number`

        - `file_id: string or null`

        - `start_page_number: number`

          minimum: 1

      - `BetaCitationContentBlockLocation object`

        - `type: "content_block_location"`

          default: content_block_location

        - `cited_text: string`

          The full text of the cited block range, concatenated.

          Always equals the contents of `content[start_block_index:end_block_index]` joined together. The text block is the minimal citable unit; this field is never a substring of a single block. Not counted toward output tokens, and not counted toward input tokens when sent back in subsequent turns.

        - `document_index: number`

          minimum: 0

        - `document_title: string or null`

        - `end_block_index: number`

          Exclusive 0-based end index of the cited block range in the source's `content` array.

          Always greater than `start_block_index`; a single-block citation has `end_block_index = start_block_index + 1`.

        - `file_id: string or null`

        - `start_block_index: number`

          0-based index of the first cited block in the source's `content` array.

          minimum: 0

      - `BetaCitationsWebSearchResultLocation object`

        - `type: "web_search_result_location"`

          default: web_search_result_location

        - `cited_text: string`

        - `encrypted_index: string`

        - `title: string or null`

          maxLength: 512

        - `url: string`

      - `BetaCitationSearchResultLocation object`

        - `type: "search_result_location"`

          default: search_result_location

        - `cited_text: string`

          The full text of the cited block range, concatenated.

          Always equals the contents of `content[start_block_index:end_block_index]` joined together. The text block is the minimal citable unit; this field is never a substring of a single block. Not counted toward output tokens, and not counted toward input tokens when sent back in subsequent turns.

        - `end_block_index: number`

          Exclusive 0-based end index of the cited block range in the source's `content` array.

          Always greater than `start_block_index`; a single-block citation has `end_block_index = start_block_index + 1`.

        - `search_result_index: number`

          0-based index of the cited search result among all `search_result` content blocks in the request, in the order they appear across messages and tool results.

          Counted separately from `document_index`; server-side web search results are not included in this count.

          minimum: 0

        - `source: string`

        - `start_block_index: number`

          0-based index of the first cited block in the source's `content` array.

          minimum: 0

        - `title: string or null`

    - `text: string`

  - `BetaMCPToolResultImageBlock object`

    An image that an MCP tool returned. A `text` block takes the place of an image that is left out.

    - `type: "image"`

      default: image

    - `source: BetaBase64ImageSource`

      The image's media type and base64 data.

      - `BetaBase64ImageSource object`

        - `type: "base64"`

        - `data: string`

          format: byte

        - `media_type: "image/jpeg" or "image/png" or "image/gif" or "image/webp"`

          - `"image/jpeg"`

          - `"image/png"`

          - `"image/gif"`

          - `"image/webp"`

### Beta MCP Tool Result Content Param

- `BetaMCPToolResultContentParam = BetaTextBlockParam or BetaMCPToolResultImageBlockParam`

  - `BetaTextBlockParam object`

    - `type: "text"`

    - `text: string`

      minLength: 1

    - `cache_control: optional BetaCacheControlEphemeral or null`

      Create a cache control breakpoint at this content block.

      - `type: "ephemeral"`

      - `ttl: optional "5m" or "1h"`

        The time-to-live for the cache control breakpoint.

        This may be one the following values:

        - `5m`: 5 minutes
        - `1h`: 1 hour

        Defaults to `5m`. See [prompt caching pricing](https://platform.claude.com/docs/en/build-with-claude/prompt-caching?sdk=http) for details.

        - `"5m"`

        - `"1h"`

    - `citations: optional array of BetaTextCitationParam or null`

      - `BetaCitationCharLocationParam object`

        - `type: "char_location"`

        - `cited_text: string`

        - `document_index: number`

          minimum: 0

        - `document_title: string or null`

          minLength: 1, maxLength: 500

        - `end_char_index: number`

        - `start_char_index: number`

          minimum: 0

      - `BetaCitationPageLocationParam object`

        - `type: "page_location"`

        - `cited_text: string`

        - `document_index: number`

          minimum: 0

        - `document_title: string or null`

          minLength: 1, maxLength: 500

        - `end_page_number: number`

        - `start_page_number: number`

          minimum: 1

      - `BetaCitationContentBlockLocationParam object`

        - `type: "content_block_location"`

        - `cited_text: string`

          The full text of the cited block range, concatenated.

          Always equals the contents of `content[start_block_index:end_block_index]` joined together. The text block is the minimal citable unit; this field is never a substring of a single block. Not counted toward output tokens, and not counted toward input tokens when sent back in subsequent turns.

        - `document_index: number`

          minimum: 0

        - `document_title: string or null`

          minLength: 1, maxLength: 500

        - `end_block_index: number`

          Exclusive 0-based end index of the cited block range in the source's `content` array.

          Always greater than `start_block_index`; a single-block citation has `end_block_index = start_block_index + 1`.

        - `start_block_index: number`

          0-based index of the first cited block in the source's `content` array.

          minimum: 0

      - `BetaCitationWebSearchResultLocationParam object`

        - `type: "web_search_result_location"`

        - `cited_text: string`

        - `encrypted_index: string`

        - `title: string or null`

          minLength: 1, maxLength: 512

        - `url: string`

          minLength: 1

      - `BetaCitationSearchResultLocationParam object`

        - `type: "search_result_location"`

        - `cited_text: string`

          The full text of the cited block range, concatenated.

          Always equals the contents of `content[start_block_index:end_block_index]` joined together. The text block is the minimal citable unit; this field is never a substring of a single block. Not counted toward output tokens, and not counted toward input tokens when sent back in subsequent turns.

        - `end_block_index: number`

          Exclusive 0-based end index of the cited block range in the source's `content` array.

          Always greater than `start_block_index`; a single-block citation has `end_block_index = start_block_index + 1`.

        - `search_result_index: number`

          0-based index of the cited search result among all `search_result` content blocks in the request, in the order they appear across messages and tool results.

          Counted separately from `document_index`; server-side web search results are not included in this count.

          minimum: 0

        - `source: string`

        - `start_block_index: number`

          0-based index of the first cited block in the source's `content` array.

          minimum: 0

        - `title: string or null`

  - `BetaMCPToolResultImageBlockParam object`

    An image from an MCP tool's result, sent back from an earlier response.

    - `type: "image"`

    - `source: BetaBase64ImageSource`

      The image's media type and base64 data.

      - `BetaBase64ImageSource object`

        - `type: "base64"`

        - `data: string`

          format: byte

        - `media_type: "image/jpeg" or "image/png" or "image/gif" or "image/webp"`

          - `"image/jpeg"`

          - `"image/png"`

          - `"image/gif"`

          - `"image/webp"`

    - `transformations: optional BetaImageTransformationsParam or null`

      Configures the transformations the server applies to this image before the model observes it.

      - `oversized_image: optional "downsize" or "error"`

        What the server does when this image exceeds the model's maximum image size. `"downsize"` (the default) scales the image down to fit, which changes the dimensions the model observes without telling you. `"error"` instead rejects the request with a 400 error naming the image's dimensions and the largest dimensions that fit, so you can scale the image deliberately — your image is never silently scaled down.

        - `"downsize"`

        - `"error"`

### Beta MCP Tool Result Image Block

- `BetaMCPToolResultImageBlock object`

  An image that an MCP tool returned. A `text` block takes the place of an image that is left out.

  - `type: "image"`

    default: image

  - `source: BetaBase64ImageSource`

    The image's media type and base64 data.

    - `BetaBase64ImageSource object`

      - `type: "base64"`

      - `data: string`

        format: byte

      - `media_type: "image/jpeg" or "image/png" or "image/gif" or "image/webp"`

        - `"image/jpeg"`

        - `"image/png"`

        - `"image/gif"`

        - `"image/webp"`

### Beta MCP Tool Result Image Block Param

- `BetaMCPToolResultImageBlockParam object`

  An image from an MCP tool's result, sent back from an earlier response.

  - `type: "image"`

  - `source: BetaBase64ImageSource`

    The image's media type and base64 data.

    - `BetaBase64ImageSource object`

      - `type: "base64"`

      - `data: string`

        format: byte

      - `media_type: "image/jpeg" or "image/png" or "image/gif" or "image/webp"`

        - `"image/jpeg"`

        - `"image/png"`

        - `"image/gif"`

        - `"image/webp"`

  - `transformations: optional BetaImageTransformationsParam or null`

    Configures the transformations the server applies to this image before the model observes it.

    - `oversized_image: optional "downsize" or "error"`

      What the server does when this image exceeds the model's maximum image size. `"downsize"` (the default) scales the image down to fit, which changes the dimensions the model observes without telling you. `"error"` instead rejects the request with a 400 error naming the image's dimensions and the largest dimensions that fit, so you can scale the image deliberately — your image is never silently scaled down.

      - `"downsize"`

      - `"error"`

### Beta MCP Tool Use Block

- `BetaMCPToolUseBlock object`

  - `type: "mcp_tool_use"`

    default: mcp_tool_use

  - `id: string`

    pattern: ^[a-zA-Z0-9_-]+$

  - `input: map[unknown]`

  - `name: string`

    The name of the MCP tool

  - `server_name: string`

    The name of the MCP server

### Beta MCP Tool Use Block Param

- `BetaMCPToolUseBlockParam object`

  - `type: "mcp_tool_use"`

  - `id: string`

    pattern: ^[a-zA-Z0-9_-]+$

  - `input: map[unknown]`

  - `name: string`

  - `server_name: string`

    The name of the MCP server

  - `cache_control: optional BetaCacheControlEphemeral or null`

    Create a cache control breakpoint at this content block.

    - `type: "ephemeral"`

    - `ttl: optional "5m" or "1h"`

      The time-to-live for the cache control breakpoint.

      This may be one the following values:

      - `5m`: 5 minutes
      - `1h`: 1 hour

      Defaults to `5m`. See [prompt caching pricing](https://platform.claude.com/docs/en/build-with-claude/prompt-caching?sdk=http) for details.

      - `"5m"`

      - `"1h"`

### Beta MCP Toolset

- `BetaMCPToolset object`

  Configuration for a group of tools from an MCP server.

  Allows configuring enabled status and defer_loading for all tools
  from an MCP server, with optional per-tool overrides.

  - `type: "mcp_toolset"`

  - `mcp_server_name: string`

    Name of the MCP server to configure tools for

    minLength: 1, maxLength: 255

  - `cache_control: optional BetaCacheControlEphemeral or null`

    Create a cache control breakpoint at this content block.

    - `type: "ephemeral"`

    - `ttl: optional "5m" or "1h"`

      The time-to-live for the cache control breakpoint.

      This may be one the following values:

      - `5m`: 5 minutes
      - `1h`: 1 hour

      Defaults to `5m`. See [prompt caching pricing](https://platform.claude.com/docs/en/build-with-claude/prompt-caching?sdk=http) for details.

      - `"5m"`

      - `"1h"`

  - `configs: optional map[BetaMCPToolConfig] or null`

    Configuration overrides for specific tools, keyed by tool name

    - `defer_loading: optional boolean`

    - `enabled: optional boolean`

  - `default_config: optional BetaMCPToolDefaultConfig`

    Default configuration applied to all tools from this server

    - `defer_loading: optional boolean`

    - `enabled: optional boolean`

  - `tools: optional array of BetaMCPToolParam or null`

    The server's tool listing, pinned: when present, the server is not asked for its tools before sampling and exactly these entries, with `default_config` and `configs` applied, are the toolset's tools. Copy it from the `mcp_tool_listing` block of an earlier response.

    - `input_schema: map[unknown]`

      The tool's input schema as the MCP server lists it, verbatim.

    - `name: string`

      The tool's name as the MCP server lists it (not prefixed with the server name).

      minLength: 1

    - `description: optional string or null`

      The tool's description as the MCP server lists it.

### Beta Memory Tool 20250818

- `BetaMemoryTool20250818 object`

  - `type: "memory_20250818"`

  - `name: "memory"`

    Name of the tool.

    This is how the tool will be called by the model and in `tool_use` blocks.

  - `allowed_callers: optional array of "direct" or "code_execution_20250825" or "code_execution_20260120" or "code_execution_20260521"`

    - `"direct"`

    - `"code_execution_20250825"`

    - `"code_execution_20260120"`

    - `"code_execution_20260521"`

  - `cache_control: optional BetaCacheControlEphemeral or null`

    Create a cache control breakpoint at this content block.

    - `type: "ephemeral"`

    - `ttl: optional "5m" or "1h"`

      The time-to-live for the cache control breakpoint.

      This may be one the following values:

      - `5m`: 5 minutes
      - `1h`: 1 hour

      Defaults to `5m`. See [prompt caching pricing](https://platform.claude.com/docs/en/build-with-claude/prompt-caching?sdk=http) for details.

      - `"5m"`

      - `"1h"`

  - `defer_loading: optional boolean`

    If true, tool will not be included in initial system prompt. Only loaded when returned via tool_reference from tool search.

  - `input_examples: optional array of map[unknown]`

  - `strict: optional boolean`

    When true, guarantees schema validation on tool names and inputs

### Beta Memory Tool 20250818 Command

- `BetaMemoryTool20250818Command = BetaMemoryTool20250818ViewCommand or BetaMemoryTool20250818CreateCommand or BetaMemoryTool20250818StrReplaceCommand or 3 more`

  - `BetaMemoryTool20250818ViewCommand object`

    - `command: "view"`

      Command type identifier

      default: view

    - `path: string`

      Path to directory or file to view

    - `view_range: optional array of number`

      Optional line range for viewing specific lines

      minItems: 2, maxItems: 2

  - `BetaMemoryTool20250818CreateCommand object`

    - `command: "create"`

      Command type identifier

      default: create

    - `file_text: string`

      Content to write to the file

    - `path: string`

      Path where the file should be created

  - `BetaMemoryTool20250818StrReplaceCommand object`

    - `command: "str_replace"`

      Command type identifier

      default: str_replace

    - `new_str: string`

      Text to replace with

    - `old_str: string`

      Text to search for and replace

    - `path: string`

      Path to the file where text should be replaced

  - `BetaMemoryTool20250818InsertCommand object`

    - `command: "insert"`

      Command type identifier

      default: insert

    - `insert_line: number`

      Line number where text should be inserted

      minimum: 1

    - `insert_text: string`

      Text to insert at the specified line

    - `path: string`

      Path to the file where text should be inserted

  - `BetaMemoryTool20250818DeleteCommand object`

    - `command: "delete"`

      Command type identifier

      default: delete

    - `path: string`

      Path to the file or directory to delete

  - `BetaMemoryTool20250818RenameCommand object`

    - `command: "rename"`

      Command type identifier

      default: rename

    - `new_path: string`

      New path for the file or directory

    - `old_path: string`

      Current path of the file or directory

### Beta Memory Tool 20250818 Create Command

- `BetaMemoryTool20250818CreateCommand object`

  - `command: "create"`

    Command type identifier

    default: create

  - `file_text: string`

    Content to write to the file

  - `path: string`

    Path where the file should be created

### Beta Memory Tool 20250818 Delete Command

- `BetaMemoryTool20250818DeleteCommand object`

  - `command: "delete"`

    Command type identifier

    default: delete

  - `path: string`

    Path to the file or directory to delete

### Beta Memory Tool 20250818 Insert Command

- `BetaMemoryTool20250818InsertCommand object`

  - `command: "insert"`

    Command type identifier

    default: insert

  - `insert_line: number`

    Line number where text should be inserted

    minimum: 1

  - `insert_text: string`

    Text to insert at the specified line

  - `path: string`

    Path to the file where text should be inserted

### Beta Memory Tool 20250818 Rename Command

- `BetaMemoryTool20250818RenameCommand object`

  - `command: "rename"`

    Command type identifier

    default: rename

  - `new_path: string`

    New path for the file or directory

  - `old_path: string`

    Current path of the file or directory

### Beta Memory Tool 20250818 Str Replace Command

- `BetaMemoryTool20250818StrReplaceCommand object`

  - `command: "str_replace"`

    Command type identifier

    default: str_replace

  - `new_str: string`

    Text to replace with

  - `old_str: string`

    Text to search for and replace

  - `path: string`

    Path to the file where text should be replaced

### Beta Memory Tool 20250818 View Command

- `BetaMemoryTool20250818ViewCommand object`

  - `command: "view"`

    Command type identifier

    default: view

  - `path: string`

    Path to directory or file to view

  - `view_range: optional array of number`

    Optional line range for viewing specific lines

    minItems: 2, maxItems: 2

### Beta Message

- `BetaMessage object`

  - `type: "message"`

    Object type.

    For Messages, this is always `"message"`.

    default: message

  - `id: string`

    Unique object identifier.

    The format and length of IDs may change over time.

  - `container: BetaContainer or null`

    Information about the container used in this request.

    This will be non-null if a container tool (e.g. code execution) was used.

    - `id: string`

      Identifier for the container used in this request

    - `expires_at: string`

      The time at which the container will expire.

      format: date-time

    - `skills: array of BetaContainerSkill or null`

      Skills loaded in the container

      - `type: "anthropic" or "custom"`

        Type of skill - either 'anthropic' (built-in) or 'custom' (user-defined)

        - `"anthropic"`

        - `"custom"`

      - `skill_id: string`

        Skill ID

        minLength: 1, maxLength: 64

      - `version: string`

        The resolved version: a skill version ID for custom skills.

        minLength: 1, maxLength: 64

  - `content: array of BetaContentBlock`

    Content generated by the model.

    This is an array of content blocks, each of which has a `type` that determines its shape.

    Example:

    ```json
    [{"type": "text", "text": "Hi, I'm Claude."}]
    ```

    If the request input `messages` ended with an `assistant` turn, then the response `content` will continue directly from that last turn. You can use this to constrain the model's output.

    For example, if the input `messages` were:

    ```json
    [
      {"role": "user", "content": "What's the Greek name for Sun? (A) Sol (B) Helios (C) Sun"},
      {"role": "assistant", "content": "The best answer is ("}
    ]
    ```

    Then the response `content` might be:

    ```json
    [{"type": "text", "text": "B)"}]
    ```

    - `BetaTextBlock object`

      - `type: "text"`

        default: text

      - `citations: array of BetaTextCitation or null`

        Citations supporting the text block.

        The type of citation returned will depend on the type of document being cited. Citing a PDF results in `page_location`, plain text results in `char_location`, and content document results in `content_block_location`.

        - `BetaCitationCharLocation object`

          - `type: "char_location"`

            default: char_location

          - `cited_text: string`

          - `document_index: number`

            minimum: 0

          - `document_title: string or null`

          - `end_char_index: number`

          - `file_id: string or null`

          - `start_char_index: number`

            minimum: 0

        - `BetaCitationPageLocation object`

          - `type: "page_location"`

            default: page_location

          - `cited_text: string`

          - `document_index: number`

            minimum: 0

          - `document_title: string or null`

          - `end_page_number: number`

          - `file_id: string or null`

          - `start_page_number: number`

            minimum: 1

        - `BetaCitationContentBlockLocation object`

          - `type: "content_block_location"`

            default: content_block_location

          - `cited_text: string`

            The full text of the cited block range, concatenated.

            Always equals the contents of `content[start_block_index:end_block_index]` joined together. The text block is the minimal citable unit; this field is never a substring of a single block. Not counted toward output tokens, and not counted toward input tokens when sent back in subsequent turns.

          - `document_index: number`

            minimum: 0

          - `document_title: string or null`

          - `end_block_index: number`

            Exclusive 0-based end index of the cited block range in the source's `content` array.

            Always greater than `start_block_index`; a single-block citation has `end_block_index = start_block_index + 1`.

          - `file_id: string or null`

          - `start_block_index: number`

            0-based index of the first cited block in the source's `content` array.

            minimum: 0

        - `BetaCitationsWebSearchResultLocation object`

          - `type: "web_search_result_location"`

            default: web_search_result_location

          - `cited_text: string`

          - `encrypted_index: string`

          - `title: string or null`

            maxLength: 512

          - `url: string`

        - `BetaCitationSearchResultLocation object`

          - `type: "search_result_location"`

            default: search_result_location

          - `cited_text: string`

            The full text of the cited block range, concatenated.

            Always equals the contents of `content[start_block_index:end_block_index]` joined together. The text block is the minimal citable unit; this field is never a substring of a single block. Not counted toward output tokens, and not counted toward input tokens when sent back in subsequent turns.

          - `end_block_index: number`

            Exclusive 0-based end index of the cited block range in the source's `content` array.

            Always greater than `start_block_index`; a single-block citation has `end_block_index = start_block_index + 1`.

          - `search_result_index: number`

            0-based index of the cited search result among all `search_result` content blocks in the request, in the order they appear across messages and tool results.

            Counted separately from `document_index`; server-side web search results are not included in this count.

            minimum: 0

          - `source: string`

          - `start_block_index: number`

            0-based index of the first cited block in the source's `content` array.

            minimum: 0

          - `title: string or null`

      - `text: string`

    - `BetaThinkingBlock object`

      - `type: "thinking"`

        default: thinking

      - `signature: string`

        A value used to verify that this thinking block was generated by Claude when it is passed back to the API.

        This is an opaque field and should not be interpreted or parsed. When passing thinking blocks back to the API (required when using tools with extended thinking), pass them back exactly as received, with this field intact.

        See [extended thinking](https://platform.claude.com/docs/en/build-with-claude/extended-thinking?sdk=http) for details.

      - `thinking: string`

        The text of Claude's thinking process for this block.

    - `BetaRedactedThinkingBlock object`

      - `type: "redacted_thinking"`

        default: redacted_thinking

      - `data: string`

        The contents of this redacted thinking block, returned when portions of the model's thinking were safety-redacted. This field is opaque and encrypted, with no readable content.

        Pass `redacted_thinking` blocks back to the API unchanged when continuing a multi-turn conversation.

        See [extended thinking](https://platform.claude.com/docs/en/build-with-claude/extended-thinking?sdk=http#redacted-thinking-blocks) for details.

    - `BetaToolUseBlock object`

      - `type: "tool_use"`

        default: tool_use

      - `id: string`

        pattern: ^[a-zA-Z0-9_-]+$

      - `input: map[unknown]`

      - `name: string`

        minLength: 1

      - `caller: optional BetaDirectCaller or BetaServerToolCaller or BetaServerToolCaller20260120`

        - `BetaDirectCaller object`

          Tool invocation directly from the model.

          - `type: "direct"`

        - `BetaServerToolCaller object`

          Tool invocation generated by a server-side tool.

          - `type: "code_execution_20250825"`

          - `tool_id: string`

            pattern: ^srvtoolu_[a-zA-Z0-9_]+$

        - `BetaServerToolCaller20260120 object`

          - `type: "code_execution_20260120"`

          - `tool_id: string`

            pattern: ^srvtoolu_[a-zA-Z0-9_]+$

      - `toolset_name: optional string or null`

        For a toolset member tool_use, the toolset family.

        minLength: 1, maxLength: 64, pattern: ^[a-zA-Z0-9_-]+$

    - `BetaServerToolUseBlock object`

      - `type: "server_tool_use"`

        default: server_tool_use

      - `id: string`

        pattern: ^srvtoolu_[a-zA-Z0-9_]+$

      - `input: map[unknown]`

      - `name: "advisor" or "web_search" or "web_fetch" or 5 more`

        - `"advisor"`

        - `"web_search"`

        - `"web_fetch"`

        - `"code_execution"`

        - `"bash_code_execution"`

        - `"text_editor_code_execution"`

        - `"tool_search_tool_regex"`

        - `"tool_search_tool_bm25"`

      - `caller: optional BetaDirectCaller or BetaServerToolCaller or BetaServerToolCaller20260120`

        - `BetaDirectCaller object`

          Tool invocation directly from the model.

        - `BetaServerToolCaller object`

          Tool invocation generated by a server-side tool.

        - `BetaServerToolCaller20260120 object`

    - `BetaWebSearchToolResultBlock object`

      - `type: "web_search_tool_result"`

        default: web_search_tool_result

      - `content: BetaWebSearchToolResultBlockContent`

        - `BetaWebSearchToolResultErrorObject object`

          - `type: "web_search_tool_result_error"`

            default: web_search_tool_result_error

          - `error_code: BetaWebSearchToolResultErrorCode`

            - `"invalid_tool_input"`

            - `"unavailable"`

            - `"max_uses_exceeded"`

            - `"too_many_requests"`

            - `"query_too_long"`

            - `"request_too_large"`

        - `array of BetaWebSearchResultBlock`

          - `type: "web_search_result"`

            default: web_search_result

          - `encrypted_content: string`

          - `page_age: string or null`

          - `title: string`

          - `url: string`

      - `tool_use_id: string`

        pattern: ^srvtoolu_[a-zA-Z0-9_]+$

      - `caller: optional BetaDirectCaller or BetaServerToolCaller or BetaServerToolCaller20260120`

        - `BetaDirectCaller object`

          Tool invocation directly from the model.

        - `BetaServerToolCaller object`

          Tool invocation generated by a server-side tool.

        - `BetaServerToolCaller20260120 object`

    - `BetaWebFetchToolResultBlock object`

      - `type: "web_fetch_tool_result"`

        default: web_fetch_tool_result

      - `content: BetaWebFetchToolResultErrorBlock or BetaWebFetchBlock`

        - `BetaWebFetchToolResultErrorBlock object`

          - `type: "web_fetch_tool_result_error"`

            default: web_fetch_tool_result_error

          - `error_code: BetaWebFetchToolResultErrorCode`

            - `"invalid_tool_input"`

            - `"url_too_long"`

            - `"url_not_allowed"`

            - `"url_not_in_prior_context"`

            - `"url_not_accessible"`

            - `"unsupported_content_type"`

            - `"too_many_requests"`

            - `"max_uses_exceeded"`

            - `"unavailable"`

            - `"content_too_large"`

        - `BetaWebFetchBlock object`

          - `type: "web_fetch_result"`

            default: web_fetch_result

          - `content: BetaDocumentBlock`

            - `type: "document"`

              default: document

            - `citations: BetaCitationConfig or null`

              Citation configuration for the document

              - `enabled: boolean`

                default: false

            - `source: BetaBase64PDFSource or BetaPlainTextSource`

              - `BetaBase64PDFSource object`

                - `type: "base64"`

                - `data: string`

                  format: byte

                - `media_type: "application/pdf"`

              - `BetaPlainTextSource object`

                - `type: "text"`

                - `data: string`

                - `media_type: "text/plain"`

            - `title: string or null`

              The title of the document

          - `retrieved_at: string or null`

            ISO 8601 timestamp when the content was retrieved

          - `url: string`

            Fetched content URL

      - `tool_use_id: string`

        pattern: ^srvtoolu_[a-zA-Z0-9_]+$

      - `caller: optional BetaDirectCaller or BetaServerToolCaller or BetaServerToolCaller20260120`

        - `BetaDirectCaller object`

          Tool invocation directly from the model.

        - `BetaServerToolCaller object`

          Tool invocation generated by a server-side tool.

        - `BetaServerToolCaller20260120 object`

    - `BetaAdvisorToolResultBlock object`

      - `type: "advisor_tool_result"`

        default: advisor_tool_result

      - `content: BetaAdvisorToolResultErrorObject or BetaAdvisorResultBlock or BetaAdvisorRedactedResultBlock`

        - `BetaAdvisorToolResultErrorObject object`

          - `type: "advisor_tool_result_error"`

            default: advisor_tool_result_error

          - `error_code: "max_uses_exceeded" or "prompt_too_long" or "too_many_requests" or 4 more`

            - `"max_uses_exceeded"`

            - `"prompt_too_long"`

            - `"too_many_requests"`

            - `"overloaded"`

            - `"unavailable"`

            - `"execution_time_exceeded"`

            - `"model_not_found"`

        - `BetaAdvisorResultBlock object`

          - `type: "advisor_result"`

            default: advisor_result

          - `stop_reason: string or null`

            The advisor sub-inference's stop reason (same values as the top-level message `stop_reason`). `max_tokens` indicates the advisor's output was truncated at the tool's `max_tokens` value or the advisor model's policy cap.

          - `text: string`

        - `BetaAdvisorRedactedResultBlock object`

          - `type: "advisor_redacted_result"`

            default: advisor_redacted_result

          - `encrypted_content: string`

            Opaque blob containing the advisor's output. Round-trip verbatim; do not inspect or modify.

          - `stop_reason: string or null`

            The advisor sub-inference's stop reason (same values as the top-level message `stop_reason`).

      - `tool_use_id: string`

        pattern: ^srvtoolu_[a-zA-Z0-9_]+$

    - `BetaCodeExecutionToolResultBlock object`

      - `type: "code_execution_tool_result"`

        default: code_execution_tool_result

      - `content: BetaCodeExecutionToolResultBlockContent`

        - `BetaCodeExecutionToolResultErrorObject object`

          - `type: "code_execution_tool_result_error"`

            default: code_execution_tool_result_error

          - `error_code: BetaCodeExecutionToolResultErrorCode`

            - `"invalid_tool_input"`

            - `"unavailable"`

            - `"too_many_requests"`

            - `"execution_time_exceeded"`

        - `BetaCodeExecutionResultBlock object`

          - `type: "code_execution_result"`

            default: code_execution_result

          - `content: array of BetaCodeExecutionOutputBlock`

            - `type: "code_execution_output"`

              default: code_execution_output

            - `file_id: string`

          - `return_code: number`

          - `stderr: string`

          - `stdout: string`

        - `BetaEncryptedCodeExecutionResultBlock object`

          The output and exit code of Python code that Claude ran with the code execution tool, with standard output in encrypted form.

          The API returns this block in place of `code_execution_result` when the code called the web search tool.

          See the [programmatic tool calling guide](https://platform.claude.com/docs/en/agents-and-tools/tool-use/programmatic-tool-calling?sdk=http) to learn more about programmatic tool calling.

          - `type: "encrypted_code_execution_result"`

            default: encrypted_code_execution_result

          - `content: array of BetaCodeExecutionOutputBlock`

            - `type: "code_execution_output"`

              default: code_execution_output

            - `file_id: string`

          - `encrypted_stdout: string`

          - `return_code: number`

          - `stderr: string`

      - `tool_use_id: string`

        pattern: ^srvtoolu_[a-zA-Z0-9_]+$

    - `BetaBashCodeExecutionToolResultBlock object`

      - `type: "bash_code_execution_tool_result"`

        default: bash_code_execution_tool_result

      - `content: BetaBashCodeExecutionToolResultErrorObject or BetaBashCodeExecutionResultBlock`

        - `BetaBashCodeExecutionToolResultErrorObject object`

          - `type: "bash_code_execution_tool_result_error"`

            default: bash_code_execution_tool_result_error

          - `error_code: "invalid_tool_input" or "unavailable" or "too_many_requests" or 2 more`

            - `"invalid_tool_input"`

            - `"unavailable"`

            - `"too_many_requests"`

            - `"execution_time_exceeded"`

            - `"output_file_too_large"`

        - `BetaBashCodeExecutionResultBlock object`

          - `type: "bash_code_execution_result"`

            default: bash_code_execution_result

          - `content: array of BetaBashCodeExecutionOutputBlock`

            - `type: "bash_code_execution_output"`

              default: bash_code_execution_output

            - `file_id: string`

          - `return_code: number`

          - `stderr: string`

          - `stdout: string`

      - `tool_use_id: string`

        pattern: ^srvtoolu_[a-zA-Z0-9_]+$

    - `BetaTextEditorCodeExecutionToolResultBlock object`

      - `type: "text_editor_code_execution_tool_result"`

        default: text_editor_code_execution_tool_result

      - `content: BetaTextEditorCodeExecutionToolResultErrorObject or BetaTextEditorCodeExecutionViewResultBlock or BetaTextEditorCodeExecutionCreateResultBlock or BetaTextEditorCodeExecutionStrReplaceResultBlock`

        - `BetaTextEditorCodeExecutionToolResultErrorObject object`

          - `type: "text_editor_code_execution_tool_result_error"`

            default: text_editor_code_execution_tool_result_error

          - `error_code: "invalid_tool_input" or "unavailable" or "too_many_requests" or 2 more`

            - `"invalid_tool_input"`

            - `"unavailable"`

            - `"too_many_requests"`

            - `"execution_time_exceeded"`

            - `"file_not_found"`

          - `error_message: string or null`

        - `BetaTextEditorCodeExecutionViewResultBlock object`

          - `type: "text_editor_code_execution_view_result"`

            default: text_editor_code_execution_view_result

          - `content: string`

          - `file_type: "text" or "image" or "pdf"`

            - `"text"`

            - `"image"`

            - `"pdf"`

          - `num_lines: number or null`

          - `start_line: number or null`

          - `total_lines: number or null`

        - `BetaTextEditorCodeExecutionCreateResultBlock object`

          - `type: "text_editor_code_execution_create_result"`

            default: text_editor_code_execution_create_result

          - `is_file_update: boolean`

        - `BetaTextEditorCodeExecutionStrReplaceResultBlock object`

          - `type: "text_editor_code_execution_str_replace_result"`

            default: text_editor_code_execution_str_replace_result

          - `lines: array of string or null`

          - `new_lines: number or null`

          - `new_start: number or null`

          - `old_lines: number or null`

          - `old_start: number or null`

      - `tool_use_id: string`

        pattern: ^srvtoolu_[a-zA-Z0-9_]+$

    - `BetaToolSearchToolResultBlock object`

      - `type: "tool_search_tool_result"`

        default: tool_search_tool_result

      - `content: BetaToolSearchToolResultErrorObject or BetaToolSearchToolSearchResultBlock`

        - `BetaToolSearchToolResultErrorObject object`

          - `type: "tool_search_tool_result_error"`

            default: tool_search_tool_result_error

          - `error_code: "invalid_tool_input" or "unavailable" or "too_many_requests" or "execution_time_exceeded"`

            - `"invalid_tool_input"`

            - `"unavailable"`

            - `"too_many_requests"`

            - `"execution_time_exceeded"`

          - `error_message: string or null`

        - `BetaToolSearchToolSearchResultBlock object`

          - `type: "tool_search_tool_search_result"`

            default: tool_search_tool_search_result

          - `tool_references: array of BetaToolReferenceBlock`

            - `type: "tool_reference"`

              default: tool_reference

            - `tool_name: string`

              minLength: 1, maxLength: 256, pattern: ^[a-zA-Z0-9_-]{1,256}$

      - `tool_use_id: string`

        pattern: ^srvtoolu_[a-zA-Z0-9_]+$

    - `BetaMCPToolUseBlock object`

      - `type: "mcp_tool_use"`

        default: mcp_tool_use

      - `id: string`

        pattern: ^[a-zA-Z0-9_-]+$

      - `input: map[unknown]`

      - `name: string`

        The name of the MCP tool

      - `server_name: string`

        The name of the MCP server

    - `BetaMCPToolResultBlock object`

      - `type: "mcp_tool_result"`

        default: mcp_tool_result

      - `content: string or array of BetaMCPToolResultContent`

        - `string`

        - `BetaMCPToolResultBlockContent = array of BetaMCPToolResultContent`

          - `BetaTextBlock object`

          - `BetaMCPToolResultImageBlock object`

            An image that an MCP tool returned. A `text` block takes the place of an image that is left out.

            - `type: "image"`

              default: image

            - `source: BetaBase64ImageSource`

              The image's media type and base64 data.

              - `BetaBase64ImageSource object`

                - `type: "base64"`

                - `data: string`

                  format: byte

                - `media_type: "image/jpeg" or "image/png" or "image/gif" or "image/webp"`

                  - `"image/jpeg"`

                  - `"image/png"`

                  - `"image/gif"`

                  - `"image/webp"`

      - `is_error: boolean`

        default: false

      - `tool_use_id: string`

        pattern: ^[a-zA-Z0-9_-]+$

    - `BetaContainerUploadBlock object`

      Response model for a file uploaded to the container.

      - `type: "container_upload"`

        default: container_upload

      - `file_id: string`

    - `BetaCompactionBlock object`

      A summary that stands in for the messages it summarizes.

      A block that carries a `signature` (the compact-2026-09-04 beta) never has
      null content. A block without a `signature` has null content when no
      summary was produced. A block with null content can be sent back as
      returned, and the server ignores it.

      - `type: "compaction"`

        default: compaction

      - `content: string or null`

        The summary text, or null when no summary was produced. Never null on a block that carries a `signature`.

      - `encrypted_content: string or null`

        Opaque metadata from prior compaction, to be round-tripped verbatim

      - `signature: optional string or null`

        Signature over the summary, to be sent back with the block verbatim

      - `tool_changes: optional array of BetaResponseToolAdditionBlock or BetaResponseToolRemovalBlock or null`

        Under compact-2026-09-04, the `tool_addition` and `tool_removal` blocks that take the request's `tools` to the tool set in effect when the summarized messages end. Absent, never `[]`, when those messages held no tool block or the server did not record the changes. The request's `tools` then apply after the summary, and a caller that still needs the changes sends them itself in a `role: "system"` message after the block. Send the block back unchanged. `null` and `[]` sent back mean absent.

        - `BetaResponseToolAdditionBlock object`

          An entry of a `compaction` block's `tool_changes`: a tool the
          compacted range made available, as a reference to a `tools` entry or
          MCP toolset, or as the tool definition in effect at the end of the
          range, by value. Send it back unchanged.

          - `type: "tool_addition"`

            default: tool_addition

          - `tool: BetaResponseToolChangeToolReference or BetaResponseToolChangeMCPToolReference or BetaResponseToolChangeMCPToolsetReference or BetaToolChangeToolDefinition`

            The tool made available: a reference to a `tools` entry or MCP toolset, or a `tool_definition` carrying the definition by value.

            - `BetaResponseToolChangeToolReference object`

              Reference to a single tool, by the name the model uses to call it, as
              a `compaction` block's `tool_changes` entry reports it: a tool
              declared in `tools` or defined by an earlier `tool_addition` block.
              Send it back unchanged with the block.

              - `type: "tool_reference"`

                default: tool_reference

              - `name: string`

            - `BetaResponseToolChangeMCPToolReference object`

              Reference to a single MCP tool, by its server and its name on that
              server, as a `compaction` block's `tool_changes` entry reports it.
              Send it back unchanged with the block.

              - `type: "mcp_tool_reference"`

                default: mcp_tool_reference

              - `name: string`

              - `server_name: string`

            - `BetaResponseToolChangeMCPToolsetReference object`

              Reference to every tool in the named MCP server's toolset, as a
              `compaction` block's `tool_changes` entry reports it. Send it back
              unchanged with the block.

              - `type: "mcp_toolset_reference"`

                default: mcp_toolset_reference

              - `server_name: string`

            - `BetaToolChangeToolDefinition object`

              A tool defined by value, as a `compaction` block's `tool_changes` entry
              reports it: `definition` is the tool's definition as it was sent, in the
              form of a `tools` entry, without `cache_control`. Send it back unchanged
              with the block.

              - `type: "tool_definition"`

                default: tool_definition

              - `definition: BetaResponseToolUnion`

                - `BetaResponseTool object`

                  A custom tool definition, as sent.

                  - `type: optional "custom" or null`

                  - `input_schema: BetaResponseToolInputSchema`

                    [JSON schema](https://json-schema.org/draft/2020-12) for this tool's input.

                    This defines the shape of the `input` that your tool accepts and that the model will produce.

                    - `type: "object"`

                    - `properties: optional map[unknown] or null`

                    - `required: optional array of string or null`

                  - `name: string`

                    Name of the tool.

                    This is how the tool will be called by the model and in `tool_use` blocks.

                    minLength: 1, maxLength: 128, pattern: ^[a-zA-Z0-9_-]{1,128}$

                  - `allowed_callers: optional array of "direct" or "code_execution_20250825" or "code_execution_20260120" or "code_execution_20260521"`

                    - `"direct"`

                    - `"code_execution_20250825"`

                    - `"code_execution_20260120"`

                    - `"code_execution_20260521"`

                  - `defer_loading: optional boolean`

                    If true, tool will not be included in initial system prompt. Only loaded when returned via tool_reference from tool search.

                  - `description: optional string`

                    Description of what this tool does.

                    Tool descriptions should be as detailed as possible. The more information that the model has about what the tool is and how to use it, the better it will perform. You can use natural language descriptions to reinforce important aspects of the tool input JSON schema.

                  - `eager_input_streaming: optional boolean or null`

                    Enable eager input streaming for this tool. When true, tool input parameters will be streamed incrementally as they are generated, and types will be inferred on-the-fly rather than buffering the full JSON output. When false, streaming is disabled for this tool even if the fine-grained-tool-streaming beta is active. When null (default), uses the default behavior based on beta headers.

                  - `input_examples: optional array of map[unknown]`

                  - `strict: optional boolean`

                    When true, guarantees schema validation on tool names and inputs

                - `BetaToolBash20241022 object`

                  - `type: "bash_20241022"`

                  - `name: "bash"`

                    Name of the tool.

                    This is how the tool will be called by the model and in `tool_use` blocks.

                  - `allowed_callers: optional array of "direct" or "code_execution_20250825" or "code_execution_20260120" or "code_execution_20260521"`

                    - `"direct"`

                    - `"code_execution_20250825"`

                    - `"code_execution_20260120"`

                    - `"code_execution_20260521"`

                  - `cache_control: optional BetaCacheControlEphemeral or null`

                    Create a cache control breakpoint at this content block.

                    - `type: "ephemeral"`

                    - `ttl: optional "5m" or "1h"`

                      The time-to-live for the cache control breakpoint.

                      This may be one the following values:

                      - `5m`: 5 minutes
                      - `1h`: 1 hour

                      Defaults to `5m`. See [prompt caching pricing](https://platform.claude.com/docs/en/build-with-claude/prompt-caching?sdk=http) for details.

                      - `"5m"`

                      - `"1h"`

                  - `defer_loading: optional boolean`

                    If true, tool will not be included in initial system prompt. Only loaded when returned via tool_reference from tool search.

                  - `input_examples: optional array of map[unknown]`

                  - `strict: optional boolean`

                    When true, guarantees schema validation on tool names and inputs

                - `BetaToolBash20250124 object`

                  - `type: "bash_20250124"`

                  - `name: "bash"`

                    Name of the tool.

                    This is how the tool will be called by the model and in `tool_use` blocks.

                  - `allowed_callers: optional array of "direct" or "code_execution_20250825" or "code_execution_20260120" or "code_execution_20260521"`

                    - `"direct"`

                    - `"code_execution_20250825"`

                    - `"code_execution_20260120"`

                    - `"code_execution_20260521"`

                  - `cache_control: optional BetaCacheControlEphemeral or null`

                    Create a cache control breakpoint at this content block.

                  - `defer_loading: optional boolean`

                    If true, tool will not be included in initial system prompt. Only loaded when returned via tool_reference from tool search.

                  - `input_examples: optional array of map[unknown]`

                  - `strict: optional boolean`

                    When true, guarantees schema validation on tool names and inputs

                - `BetaCodeExecutionTool20250522 object`

                  - `type: "code_execution_20250522"`

                  - `name: "code_execution"`

                    Name of the tool.

                    This is how the tool will be called by the model and in `tool_use` blocks.

                  - `allowed_callers: optional array of "direct" or "code_execution_20250825" or "code_execution_20260120" or "code_execution_20260521"`

                    - `"direct"`

                    - `"code_execution_20250825"`

                    - `"code_execution_20260120"`

                    - `"code_execution_20260521"`

                  - `cache_control: optional BetaCacheControlEphemeral or null`

                    Create a cache control breakpoint at this content block.

                  - `defer_loading: optional boolean`

                    If true, tool will not be included in initial system prompt. Only loaded when returned via tool_reference from tool search.

                  - `strict: optional boolean`

                    When true, guarantees schema validation on tool names and inputs

                - `BetaCodeExecutionTool20250825 object`

                  - `type: "code_execution_20250825"`

                  - `name: "code_execution"`

                    Name of the tool.

                    This is how the tool will be called by the model and in `tool_use` blocks.

                  - `allowed_callers: optional array of "direct" or "code_execution_20250825" or "code_execution_20260120" or "code_execution_20260521"`

                    - `"direct"`

                    - `"code_execution_20250825"`

                    - `"code_execution_20260120"`

                    - `"code_execution_20260521"`

                  - `cache_control: optional BetaCacheControlEphemeral or null`

                    Create a cache control breakpoint at this content block.

                  - `defer_loading: optional boolean`

                    If true, tool will not be included in initial system prompt. Only loaded when returned via tool_reference from tool search.

                  - `strict: optional boolean`

                    When true, guarantees schema validation on tool names and inputs

                - `BetaCodeExecutionTool20260120 object`

                  A `tools` entry for the code execution tool, version `code_execution_20260120`. It adds REPL state persistence to version `code_execution_20250825`.

                  REPL state persistence applies with programmatic tool calling. With it, the Python interpreter state, such as variable bindings, persists across requests that reuse the container.

                  See the [code execution tool guide](https://platform.claude.com/docs/en/agents-and-tools/tool-use/code-execution-tool?sdk=http#tool-versions) to learn what each tool version adds.

                  - `type: "code_execution_20260120"`

                  - `name: "code_execution"`

                    Name of the tool.

                    This is how the tool will be called by the model and in `tool_use` blocks.

                  - `allowed_callers: optional array of "direct" or "code_execution_20250825" or "code_execution_20260120" or "code_execution_20260521"`

                    - `"direct"`

                    - `"code_execution_20250825"`

                    - `"code_execution_20260120"`

                    - `"code_execution_20260521"`

                  - `cache_control: optional BetaCacheControlEphemeral or null`

                    Create a cache control breakpoint at this content block.

                  - `defer_loading: optional boolean`

                    If true, tool will not be included in initial system prompt. Only loaded when returned via tool_reference from tool search.

                  - `strict: optional boolean`

                    When true, guarantees schema validation on tool names and inputs

                - `BetaCodeExecutionTool20260521 object`

                  Code execution tool with REPL state persistence.

                  - `type: "code_execution_20260521"`

                  - `name: "code_execution"`

                    Name of the tool.

                    This is how the tool will be called by the model and in `tool_use` blocks.

                  - `allowed_callers: optional array of "direct" or "code_execution_20250825" or "code_execution_20260120" or "code_execution_20260521"`

                    - `"direct"`

                    - `"code_execution_20250825"`

                    - `"code_execution_20260120"`

                    - `"code_execution_20260521"`

                  - `cache_control: optional BetaCacheControlEphemeral or null`

                    Create a cache control breakpoint at this content block.

                  - `defer_loading: optional boolean`

                    If true, tool will not be included in initial system prompt. Only loaded when returned via tool_reference from tool search.

                  - `strict: optional boolean`

                    When true, guarantees schema validation on tool names and inputs

                - `BetaBrowserToolset20260801 object`

                  The browser toolset: a single `tools[]` entry (carrying no
                  `name`) that declares the browser tool family. The model is served
                  the family's tool with any members disabled via `configs` removed
                  from its schema.

                  - `type: "browser_toolset_20260801"`

                  - `cache_control: optional BetaCacheControlEphemeral or null`

                    Create a cache control breakpoint at this content block.

                  - `configs: optional BetaBrowserToolsetConfigs or null`

                    Sparse per-member overrides, keyed by member name. Absent, null, and {} are equivalent; a member's defaults apply wherever its key is absent.

                    - `type: optional BetaBrowserTypeConfig or null`

                      `type`'s config overrides.

                      - `defer_loading: optional boolean or null`

                        Defer loading for this member. Must resolve to the same value on every enabled member of the toolset.

                      - `enabled: optional boolean or null`

                        Whether this member is offered to the model. Default is per member, per the toolset's documentation. A member whose enabled resolves false is withheld from the served schema.

                    - `close_tab: optional BetaBrowserCloseTabConfig or null`

                      `close_tab`'s config overrides.

                      - `defer_loading: optional boolean or null`

                        Defer loading for this member. Must resolve to the same value on every enabled member of the toolset.

                      - `enabled: optional boolean or null`

                        Whether this member is offered to the model. Default is per member, per the toolset's documentation. A member whose enabled resolves false is withheld from the served schema.

                    - `double_click: optional BetaBrowserDoubleClickConfig or null`

                      `double_click`'s config overrides.

                      - `defer_loading: optional boolean or null`

                        Defer loading for this member. Must resolve to the same value on every enabled member of the toolset.

                      - `enabled: optional boolean or null`

                        Whether this member is offered to the model. Default is per member, per the toolset's documentation. A member whose enabled resolves false is withheld from the served schema.

                    - `file_upload: optional BetaBrowserFileUploadConfig or null`

                      `file_upload`'s config overrides.

                      - `defer_loading: optional boolean or null`

                        Defer loading for this member. Must resolve to the same value on every enabled member of the toolset.

                      - `enabled: optional boolean or null`

                        Whether this member is offered to the model. Default is per member, per the toolset's documentation. A member whose enabled resolves false is withheld from the served schema.

                    - `find: optional BetaBrowserFindConfig or null`

                      `find`'s config overrides.

                      - `defer_loading: optional boolean or null`

                        Defer loading for this member. Must resolve to the same value on every enabled member of the toolset.

                      - `enabled: optional boolean or null`

                        Whether this member is offered to the model. Default is per member, per the toolset's documentation. A member whose enabled resolves false is withheld from the served schema.

                    - `form_input: optional BetaBrowserFormInputConfig or null`

                      `form_input`'s config overrides.

                      - `defer_loading: optional boolean or null`

                        Defer loading for this member. Must resolve to the same value on every enabled member of the toolset.

                      - `enabled: optional boolean or null`

                        Whether this member is offered to the model. Default is per member, per the toolset's documentation. A member whose enabled resolves false is withheld from the served schema.

                    - `get_page_text: optional BetaBrowserGetPageTextConfig or null`

                      `get_page_text`'s config overrides.

                      - `defer_loading: optional boolean or null`

                        Defer loading for this member. Must resolve to the same value on every enabled member of the toolset.

                      - `enabled: optional boolean or null`

                        Whether this member is offered to the model. Default is per member, per the toolset's documentation. A member whose enabled resolves false is withheld from the served schema.

                    - `hold_key: optional BetaBrowserHoldKeyConfig or null`

                      `hold_key`'s config overrides.

                      - `defer_loading: optional boolean or null`

                        Defer loading for this member. Must resolve to the same value on every enabled member of the toolset.

                      - `enabled: optional boolean or null`

                        Whether this member is offered to the model. Default is per member, per the toolset's documentation. A member whose enabled resolves false is withheld from the served schema.

                    - `hover: optional BetaBrowserHoverConfig or null`

                      `hover`'s config overrides.

                      - `defer_loading: optional boolean or null`

                        Defer loading for this member. Must resolve to the same value on every enabled member of the toolset.

                      - `enabled: optional boolean or null`

                        Whether this member is offered to the model. Default is per member, per the toolset's documentation. A member whose enabled resolves false is withheld from the served schema.

                    - `javascript_exec: optional BetaBrowserJavaScriptExecConfig or null`

                      `javascript_exec`'s config overrides.

                      - `defer_loading: optional boolean or null`

                        Defer loading for this member. Must resolve to the same value on every enabled member of the toolset.

                      - `enabled: optional boolean or null`

                        Whether this member is offered to the model. Default is per member, per the toolset's documentation. A member whose enabled resolves false is withheld from the served schema.

                    - `key: optional BetaBrowserKeyConfig or null`

                      `key`'s config overrides.

                      - `defer_loading: optional boolean or null`

                        Defer loading for this member. Must resolve to the same value on every enabled member of the toolset.

                      - `enabled: optional boolean or null`

                        Whether this member is offered to the model. Default is per member, per the toolset's documentation. A member whose enabled resolves false is withheld from the served schema.

                    - `left_click: optional BetaBrowserLeftClickConfig or null`

                      `left_click`'s config overrides.

                      - `defer_loading: optional boolean or null`

                        Defer loading for this member. Must resolve to the same value on every enabled member of the toolset.

                      - `enabled: optional boolean or null`

                        Whether this member is offered to the model. Default is per member, per the toolset's documentation. A member whose enabled resolves false is withheld from the served schema.

                    - `left_click_drag: optional BetaBrowserLeftClickDragConfig or null`

                      `left_click_drag`'s config overrides.

                      - `defer_loading: optional boolean or null`

                        Defer loading for this member. Must resolve to the same value on every enabled member of the toolset.

                      - `enabled: optional boolean or null`

                        Whether this member is offered to the model. Default is per member, per the toolset's documentation. A member whose enabled resolves false is withheld from the served schema.

                    - `left_mouse_down: optional BetaBrowserLeftMouseDownConfig or null`

                      `left_mouse_down`'s config overrides.

                      - `defer_loading: optional boolean or null`

                        Defer loading for this member. Must resolve to the same value on every enabled member of the toolset.

                      - `enabled: optional boolean or null`

                        Whether this member is offered to the model. Default is per member, per the toolset's documentation. A member whose enabled resolves false is withheld from the served schema.

                    - `left_mouse_up: optional BetaBrowserLeftMouseUpConfig or null`

                      `left_mouse_up`'s config overrides.

                      - `defer_loading: optional boolean or null`

                        Defer loading for this member. Must resolve to the same value on every enabled member of the toolset.

                      - `enabled: optional boolean or null`

                        Whether this member is offered to the model. Default is per member, per the toolset's documentation. A member whose enabled resolves false is withheld from the served schema.

                    - `list_tabs: optional BetaBrowserListTabsConfig or null`

                      `list_tabs`'s config overrides.

                      - `defer_loading: optional boolean or null`

                        Defer loading for this member. Must resolve to the same value on every enabled member of the toolset.

                      - `enabled: optional boolean or null`

                        Whether this member is offered to the model. Default is per member, per the toolset's documentation. A member whose enabled resolves false is withheld from the served schema.

                    - `middle_click: optional BetaBrowserMiddleClickConfig or null`

                      `middle_click`'s config overrides.

                      - `defer_loading: optional boolean or null`

                        Defer loading for this member. Must resolve to the same value on every enabled member of the toolset.

                      - `enabled: optional boolean or null`

                        Whether this member is offered to the model. Default is per member, per the toolset's documentation. A member whose enabled resolves false is withheld from the served schema.

                    - `mouse_move: optional BetaBrowserMouseMoveConfig or null`

                      `mouse_move`'s config overrides.

                      - `defer_loading: optional boolean or null`

                        Defer loading for this member. Must resolve to the same value on every enabled member of the toolset.

                      - `enabled: optional boolean or null`

                        Whether this member is offered to the model. Default is per member, per the toolset's documentation. A member whose enabled resolves false is withheld from the served schema.

                    - `navigate: optional BetaBrowserNavigateConfig or null`

                      `navigate`'s config overrides.

                      - `defer_loading: optional boolean or null`

                        Defer loading for this member. Must resolve to the same value on every enabled member of the toolset.

                      - `enabled: optional boolean or null`

                        Whether this member is offered to the model. Default is per member, per the toolset's documentation. A member whose enabled resolves false is withheld from the served schema.

                    - `new_tab: optional BetaBrowserNewTabConfig or null`

                      `new_tab`'s config overrides.

                      - `defer_loading: optional boolean or null`

                        Defer loading for this member. Must resolve to the same value on every enabled member of the toolset.

                      - `enabled: optional boolean or null`

                        Whether this member is offered to the model. Default is per member, per the toolset's documentation. A member whose enabled resolves false is withheld from the served schema.

                    - `read_console: optional BetaBrowserReadConsoleConfig or null`

                      `read_console`'s config overrides.

                      - `defer_loading: optional boolean or null`

                        Defer loading for this member. Must resolve to the same value on every enabled member of the toolset.

                      - `enabled: optional boolean or null`

                        Whether this member is offered to the model. Default is per member, per the toolset's documentation. A member whose enabled resolves false is withheld from the served schema.

                    - `read_network: optional BetaBrowserReadNetworkConfig or null`

                      `read_network`'s config overrides.

                      - `defer_loading: optional boolean or null`

                        Defer loading for this member. Must resolve to the same value on every enabled member of the toolset.

                      - `enabled: optional boolean or null`

                        Whether this member is offered to the model. Default is per member, per the toolset's documentation. A member whose enabled resolves false is withheld from the served schema.

                    - `read_page: optional BetaBrowserReadPageConfig or null`

                      `read_page`'s config overrides.

                      - `defer_loading: optional boolean or null`

                        Defer loading for this member. Must resolve to the same value on every enabled member of the toolset.

                      - `enabled: optional boolean or null`

                        Whether this member is offered to the model. Default is per member, per the toolset's documentation. A member whose enabled resolves false is withheld from the served schema.

                    - `right_click: optional BetaBrowserRightClickConfig or null`

                      `right_click`'s config overrides.

                      - `defer_loading: optional boolean or null`

                        Defer loading for this member. Must resolve to the same value on every enabled member of the toolset.

                      - `enabled: optional boolean or null`

                        Whether this member is offered to the model. Default is per member, per the toolset's documentation. A member whose enabled resolves false is withheld from the served schema.

                    - `screenshot: optional BetaBrowserScreenshotConfig or null`

                      `screenshot`'s config overrides.

                      - `defer_loading: optional boolean or null`

                        Defer loading for this member. Must resolve to the same value on every enabled member of the toolset.

                      - `enabled: optional boolean or null`

                        Whether this member is offered to the model. Default is per member, per the toolset's documentation. A member whose enabled resolves false is withheld from the served schema.

                    - `scroll: optional BetaBrowserScrollConfig or null`

                      `scroll`'s config overrides.

                      - `defer_loading: optional boolean or null`

                        Defer loading for this member. Must resolve to the same value on every enabled member of the toolset.

                      - `enabled: optional boolean or null`

                        Whether this member is offered to the model. Default is per member, per the toolset's documentation. A member whose enabled resolves false is withheld from the served schema.

                    - `scroll_to: optional BetaBrowserScrollToConfig or null`

                      `scroll_to`'s config overrides.

                      - `defer_loading: optional boolean or null`

                        Defer loading for this member. Must resolve to the same value on every enabled member of the toolset.

                      - `enabled: optional boolean or null`

                        Whether this member is offered to the model. Default is per member, per the toolset's documentation. A member whose enabled resolves false is withheld from the served schema.

                    - `switch_tab: optional BetaBrowserSwitchTabConfig or null`

                      `switch_tab`'s config overrides.

                      - `defer_loading: optional boolean or null`

                        Defer loading for this member. Must resolve to the same value on every enabled member of the toolset.

                      - `enabled: optional boolean or null`

                        Whether this member is offered to the model. Default is per member, per the toolset's documentation. A member whose enabled resolves false is withheld from the served schema.

                    - `triple_click: optional BetaBrowserTripleClickConfig or null`

                      `triple_click`'s config overrides.

                      - `defer_loading: optional boolean or null`

                        Defer loading for this member. Must resolve to the same value on every enabled member of the toolset.

                      - `enabled: optional boolean or null`

                        Whether this member is offered to the model. Default is per member, per the toolset's documentation. A member whose enabled resolves false is withheld from the served schema.

                    - `wait: optional BetaBrowserWaitConfig or null`

                      `wait`'s config overrides.

                      - `defer_loading: optional boolean or null`

                        Defer loading for this member. Must resolve to the same value on every enabled member of the toolset.

                      - `enabled: optional boolean or null`

                        Whether this member is offered to the model. Default is per member, per the toolset's documentation. A member whose enabled resolves false is withheld from the served schema.

                    - `zoom: optional BetaBrowserZoomConfig or null`

                      `zoom`'s config overrides.

                      - `defer_loading: optional boolean or null`

                        Defer loading for this member. Must resolve to the same value on every enabled member of the toolset.

                      - `enabled: optional boolean or null`

                        Whether this member is offered to the model. Default is per member, per the toolset's documentation. A member whose enabled resolves false is withheld from the served schema.

                - `BetaToolComputerUse20241022 object`

                  - `type: "computer_20241022"`

                  - `display_height_px: number`

                    The height of the display in pixels.

                    minimum: 1

                  - `display_width_px: number`

                    The width of the display in pixels.

                    minimum: 1

                  - `name: "computer"`

                    Name of the tool.

                    This is how the tool will be called by the model and in `tool_use` blocks.

                  - `allowed_callers: optional array of "direct" or "code_execution_20250825" or "code_execution_20260120" or "code_execution_20260521"`

                    - `"direct"`

                    - `"code_execution_20250825"`

                    - `"code_execution_20260120"`

                    - `"code_execution_20260521"`

                  - `cache_control: optional BetaCacheControlEphemeral or null`

                    Create a cache control breakpoint at this content block.

                  - `defer_loading: optional boolean`

                    If true, tool will not be included in initial system prompt. Only loaded when returned via tool_reference from tool search.

                  - `display_number: optional number or null`

                    The X11 display number (e.g. 0, 1) for the display.

                    minimum: 0

                  - `input_examples: optional array of map[unknown]`

                  - `strict: optional boolean`

                    When true, guarantees schema validation on tool names and inputs

                - `BetaMemoryTool20250818 object`

                  - `type: "memory_20250818"`

                  - `name: "memory"`

                    Name of the tool.

                    This is how the tool will be called by the model and in `tool_use` blocks.

                  - `allowed_callers: optional array of "direct" or "code_execution_20250825" or "code_execution_20260120" or "code_execution_20260521"`

                    - `"direct"`

                    - `"code_execution_20250825"`

                    - `"code_execution_20260120"`

                    - `"code_execution_20260521"`

                  - `cache_control: optional BetaCacheControlEphemeral or null`

                    Create a cache control breakpoint at this content block.

                  - `defer_loading: optional boolean`

                    If true, tool will not be included in initial system prompt. Only loaded when returned via tool_reference from tool search.

                  - `input_examples: optional array of map[unknown]`

                  - `strict: optional boolean`

                    When true, guarantees schema validation on tool names and inputs

                - `BetaToolComputerUse20250124 object`

                  - `type: "computer_20250124"`

                  - `display_height_px: number`

                    The height of the display in pixels.

                    minimum: 1

                  - `display_width_px: number`

                    The width of the display in pixels.

                    minimum: 1

                  - `name: "computer"`

                    Name of the tool.

                    This is how the tool will be called by the model and in `tool_use` blocks.

                  - `allowed_callers: optional array of "direct" or "code_execution_20250825" or "code_execution_20260120" or "code_execution_20260521"`

                    - `"direct"`

                    - `"code_execution_20250825"`

                    - `"code_execution_20260120"`

                    - `"code_execution_20260521"`

                  - `cache_control: optional BetaCacheControlEphemeral or null`

                    Create a cache control breakpoint at this content block.

                  - `defer_loading: optional boolean`

                    If true, tool will not be included in initial system prompt. Only loaded when returned via tool_reference from tool search.

                  - `display_number: optional number or null`

                    The X11 display number (e.g. 0, 1) for the display.

                    minimum: 0

                  - `input_examples: optional array of map[unknown]`

                  - `strict: optional boolean`

                    When true, guarantees schema validation on tool names and inputs

                - `BetaToolTextEditor20241022 object`

                  - `type: "text_editor_20241022"`

                  - `name: "str_replace_editor"`

                    Name of the tool.

                    This is how the tool will be called by the model and in `tool_use` blocks.

                  - `allowed_callers: optional array of "direct" or "code_execution_20250825" or "code_execution_20260120" or "code_execution_20260521"`

                    - `"direct"`

                    - `"code_execution_20250825"`

                    - `"code_execution_20260120"`

                    - `"code_execution_20260521"`

                  - `cache_control: optional BetaCacheControlEphemeral or null`

                    Create a cache control breakpoint at this content block.

                  - `defer_loading: optional boolean`

                    If true, tool will not be included in initial system prompt. Only loaded when returned via tool_reference from tool search.

                  - `input_examples: optional array of map[unknown]`

                  - `strict: optional boolean`

                    When true, guarantees schema validation on tool names and inputs

                - `BetaToolComputerUse20251124 object`

                  - `type: "computer_20251124"`

                  - `display_height_px: number`

                    The height of the display in pixels.

                    minimum: 1

                  - `display_width_px: number`

                    The width of the display in pixels.

                    minimum: 1

                  - `name: "computer"`

                    Name of the tool.

                    This is how the tool will be called by the model and in `tool_use` blocks.

                  - `allowed_callers: optional array of "direct" or "code_execution_20250825" or "code_execution_20260120" or "code_execution_20260521"`

                    - `"direct"`

                    - `"code_execution_20250825"`

                    - `"code_execution_20260120"`

                    - `"code_execution_20260521"`

                  - `cache_control: optional BetaCacheControlEphemeral or null`

                    Create a cache control breakpoint at this content block.

                  - `defer_loading: optional boolean`

                    If true, tool will not be included in initial system prompt. Only loaded when returned via tool_reference from tool search.

                  - `display_number: optional number or null`

                    The X11 display number (e.g. 0, 1) for the display.

                    minimum: 0

                  - `enable_zoom: optional boolean`

                    Whether to enable an action to take a zoomed-in screenshot of the screen.

                  - `input_examples: optional array of map[unknown]`

                  - `strict: optional boolean`

                    When true, guarantees schema validation on tool names and inputs

                - `BetaComputerToolset20260801 object`

                  The computer toolset: a single `tools[]` entry (carrying no
                  `name`) that declares the computer tool family. The model is
                  served the family's tool with any members disabled via `configs`
                  removed from its schema. Every member is enabled by default, zoom
                  included. The single-tool options `display_number` and
                  `enable_zoom` are not fields of a toolset entry — it carries only
                  `type`, `configs`, and `cache_control`; zoom is controlled
                  via `configs.zoom.enabled`.

                  - `type: "computer_toolset_20260801"`

                  - `cache_control: optional BetaCacheControlEphemeral or null`

                    Create a cache control breakpoint at this content block.

                  - `configs: optional BetaComputerToolsetConfigs or null`

                    Sparse per-member overrides, keyed by member name. Absent, null, and {} are equivalent; a member's defaults apply wherever its key is absent.

                    - `type: optional BetaComputerTypeConfig or null`

                      `type`'s config overrides.

                      - `defer_loading: optional boolean or null`

                        Defer loading for this member. Must resolve to the same value on every enabled member of the toolset.

                      - `enabled: optional boolean or null`

                        Whether this member is offered to the model. Default is per member, per the toolset's documentation. A member whose enabled resolves false is withheld from the served schema.

                    - `cursor_position: optional BetaComputerCursorPositionConfig or null`

                      `cursor_position`'s config overrides.

                      - `defer_loading: optional boolean or null`

                        Defer loading for this member. Must resolve to the same value on every enabled member of the toolset.

                      - `enabled: optional boolean or null`

                        Whether this member is offered to the model. Default is per member, per the toolset's documentation. A member whose enabled resolves false is withheld from the served schema.

                    - `double_click: optional BetaComputerDoubleClickConfig or null`

                      `double_click`'s config overrides.

                      - `defer_loading: optional boolean or null`

                        Defer loading for this member. Must resolve to the same value on every enabled member of the toolset.

                      - `enabled: optional boolean or null`

                        Whether this member is offered to the model. Default is per member, per the toolset's documentation. A member whose enabled resolves false is withheld from the served schema.

                    - `hold_key: optional BetaComputerHoldKeyConfig or null`

                      `hold_key`'s config overrides.

                      - `defer_loading: optional boolean or null`

                        Defer loading for this member. Must resolve to the same value on every enabled member of the toolset.

                      - `enabled: optional boolean or null`

                        Whether this member is offered to the model. Default is per member, per the toolset's documentation. A member whose enabled resolves false is withheld from the served schema.

                    - `key: optional BetaComputerKeyConfig or null`

                      `key`'s config overrides.

                      - `defer_loading: optional boolean or null`

                        Defer loading for this member. Must resolve to the same value on every enabled member of the toolset.

                      - `enabled: optional boolean or null`

                        Whether this member is offered to the model. Default is per member, per the toolset's documentation. A member whose enabled resolves false is withheld from the served schema.

                    - `left_click: optional BetaComputerLeftClickConfig or null`

                      `left_click`'s config overrides.

                      - `defer_loading: optional boolean or null`

                        Defer loading for this member. Must resolve to the same value on every enabled member of the toolset.

                      - `enabled: optional boolean or null`

                        Whether this member is offered to the model. Default is per member, per the toolset's documentation. A member whose enabled resolves false is withheld from the served schema.

                    - `left_click_drag: optional BetaComputerLeftClickDragConfig or null`

                      `left_click_drag`'s config overrides.

                      - `defer_loading: optional boolean or null`

                        Defer loading for this member. Must resolve to the same value on every enabled member of the toolset.

                      - `enabled: optional boolean or null`

                        Whether this member is offered to the model. Default is per member, per the toolset's documentation. A member whose enabled resolves false is withheld from the served schema.

                    - `left_mouse_down: optional BetaComputerLeftMouseDownConfig or null`

                      `left_mouse_down`'s config overrides.

                      - `defer_loading: optional boolean or null`

                        Defer loading for this member. Must resolve to the same value on every enabled member of the toolset.

                      - `enabled: optional boolean or null`

                        Whether this member is offered to the model. Default is per member, per the toolset's documentation. A member whose enabled resolves false is withheld from the served schema.

                    - `left_mouse_up: optional BetaComputerLeftMouseUpConfig or null`

                      `left_mouse_up`'s config overrides.

                      - `defer_loading: optional boolean or null`

                        Defer loading for this member. Must resolve to the same value on every enabled member of the toolset.

                      - `enabled: optional boolean or null`

                        Whether this member is offered to the model. Default is per member, per the toolset's documentation. A member whose enabled resolves false is withheld from the served schema.

                    - `middle_click: optional BetaComputerMiddleClickConfig or null`

                      `middle_click`'s config overrides.

                      - `defer_loading: optional boolean or null`

                        Defer loading for this member. Must resolve to the same value on every enabled member of the toolset.

                      - `enabled: optional boolean or null`

                        Whether this member is offered to the model. Default is per member, per the toolset's documentation. A member whose enabled resolves false is withheld from the served schema.

                    - `mouse_move: optional BetaComputerMouseMoveConfig or null`

                      `mouse_move`'s config overrides.

                      - `defer_loading: optional boolean or null`

                        Defer loading for this member. Must resolve to the same value on every enabled member of the toolset.

                      - `enabled: optional boolean or null`

                        Whether this member is offered to the model. Default is per member, per the toolset's documentation. A member whose enabled resolves false is withheld from the served schema.

                    - `right_click: optional BetaComputerRightClickConfig or null`

                      `right_click`'s config overrides.

                      - `defer_loading: optional boolean or null`

                        Defer loading for this member. Must resolve to the same value on every enabled member of the toolset.

                      - `enabled: optional boolean or null`

                        Whether this member is offered to the model. Default is per member, per the toolset's documentation. A member whose enabled resolves false is withheld from the served schema.

                    - `screenshot: optional BetaComputerScreenshotConfig or null`

                      `screenshot`'s config overrides.

                      - `defer_loading: optional boolean or null`

                        Defer loading for this member. Must resolve to the same value on every enabled member of the toolset.

                      - `enabled: optional boolean or null`

                        Whether this member is offered to the model. Default is per member, per the toolset's documentation. A member whose enabled resolves false is withheld from the served schema.

                    - `scroll: optional BetaComputerScrollConfig or null`

                      `scroll`'s config overrides.

                      - `defer_loading: optional boolean or null`

                        Defer loading for this member. Must resolve to the same value on every enabled member of the toolset.

                      - `enabled: optional boolean or null`

                        Whether this member is offered to the model. Default is per member, per the toolset's documentation. A member whose enabled resolves false is withheld from the served schema.

                    - `triple_click: optional BetaComputerTripleClickConfig or null`

                      `triple_click`'s config overrides.

                      - `defer_loading: optional boolean or null`

                        Defer loading for this member. Must resolve to the same value on every enabled member of the toolset.

                      - `enabled: optional boolean or null`

                        Whether this member is offered to the model. Default is per member, per the toolset's documentation. A member whose enabled resolves false is withheld from the served schema.

                    - `wait: optional BetaComputerWaitConfig or null`

                      `wait`'s config overrides.

                      - `defer_loading: optional boolean or null`

                        Defer loading for this member. Must resolve to the same value on every enabled member of the toolset.

                      - `enabled: optional boolean or null`

                        Whether this member is offered to the model. Default is per member, per the toolset's documentation. A member whose enabled resolves false is withheld from the served schema.

                    - `zoom: optional BetaComputerZoomConfig or null`

                      `zoom`'s config overrides.

                      - `defer_loading: optional boolean or null`

                        Defer loading for this member. Must resolve to the same value on every enabled member of the toolset.

                      - `enabled: optional boolean or null`

                        Whether this member is offered to the model. Default is per member, per the toolset's documentation. A member whose enabled resolves false is withheld from the served schema.

                - `BetaToolTextEditor20250124 object`

                  - `type: "text_editor_20250124"`

                  - `name: "str_replace_editor"`

                    Name of the tool.

                    This is how the tool will be called by the model and in `tool_use` blocks.

                  - `allowed_callers: optional array of "direct" or "code_execution_20250825" or "code_execution_20260120" or "code_execution_20260521"`

                    - `"direct"`

                    - `"code_execution_20250825"`

                    - `"code_execution_20260120"`

                    - `"code_execution_20260521"`

                  - `cache_control: optional BetaCacheControlEphemeral or null`

                    Create a cache control breakpoint at this content block.

                  - `defer_loading: optional boolean`

                    If true, tool will not be included in initial system prompt. Only loaded when returned via tool_reference from tool search.

                  - `input_examples: optional array of map[unknown]`

                  - `strict: optional boolean`

                    When true, guarantees schema validation on tool names and inputs

                - `BetaToolTextEditor20250429 object`

                  - `type: "text_editor_20250429"`

                  - `name: "str_replace_based_edit_tool"`

                    Name of the tool.

                    This is how the tool will be called by the model and in `tool_use` blocks.

                  - `allowed_callers: optional array of "direct" or "code_execution_20250825" or "code_execution_20260120" or "code_execution_20260521"`

                    - `"direct"`

                    - `"code_execution_20250825"`

                    - `"code_execution_20260120"`

                    - `"code_execution_20260521"`

                  - `cache_control: optional BetaCacheControlEphemeral or null`

                    Create a cache control breakpoint at this content block.

                  - `defer_loading: optional boolean`

                    If true, tool will not be included in initial system prompt. Only loaded when returned via tool_reference from tool search.

                  - `input_examples: optional array of map[unknown]`

                  - `strict: optional boolean`

                    When true, guarantees schema validation on tool names and inputs

                - `BetaToolTextEditor20250728 object`

                  - `type: "text_editor_20250728"`

                  - `name: "str_replace_based_edit_tool"`

                    Name of the tool.

                    This is how the tool will be called by the model and in `tool_use` blocks.

                  - `allowed_callers: optional array of "direct" or "code_execution_20250825" or "code_execution_20260120" or "code_execution_20260521"`

                    - `"direct"`

                    - `"code_execution_20250825"`

                    - `"code_execution_20260120"`

                    - `"code_execution_20260521"`

                  - `cache_control: optional BetaCacheControlEphemeral or null`

                    Create a cache control breakpoint at this content block.

                  - `defer_loading: optional boolean`

                    If true, tool will not be included in initial system prompt. Only loaded when returned via tool_reference from tool search.

                  - `input_examples: optional array of map[unknown]`

                  - `max_characters: optional number or null`

                    Maximum number of characters to display when viewing a file. If not specified, defaults to displaying the full file.

                    minimum: 1

                  - `strict: optional boolean`

                    When true, guarantees schema validation on tool names and inputs

                - `BetaWebSearchTool20250305 object`

                  - `type: "web_search_20250305"`

                  - `name: "web_search"`

                    Name of the tool.

                    This is how the tool will be called by the model and in `tool_use` blocks.

                  - `allowed_callers: optional array of "direct" or "code_execution_20250825" or "code_execution_20260120" or "code_execution_20260521"`

                    - `"direct"`

                    - `"code_execution_20250825"`

                    - `"code_execution_20260120"`

                    - `"code_execution_20260521"`

                  - `allowed_domains: optional array of string or null`

                    If provided, only these domains will be included in results. Cannot be used alongside `blocked_domains`.

                  - `blocked_domains: optional array of string or null`

                    If provided, these domains will never appear in results. Cannot be used alongside `allowed_domains`.

                  - `cache_control: optional BetaCacheControlEphemeral or null`

                    Create a cache control breakpoint at this content block.

                  - `defer_loading: optional boolean`

                    If true, tool will not be included in initial system prompt. Only loaded when returned via tool_reference from tool search.

                  - `max_uses: optional number or null`

                    Maximum number of times the tool can be used in the API request.

                    minimum: 1

                  - `strict: optional boolean`

                    When true, guarantees schema validation on tool names and inputs

                  - `user_location: optional BetaUserLocation or null`

                    Parameters for the user's location. Used to provide more relevant search results.

                    - `type: "approximate"`

                    - `city: optional string or null`

                      The city of the user.

                      minLength: 1, maxLength: 255

                    - `country: optional string or null`

                      The two letter [ISO country code](https://en.wikipedia.org/wiki/ISO_3166-1_alpha-2) of the user.

                      minLength: 2, maxLength: 2

                    - `region: optional string or null`

                      The region of the user.

                      minLength: 1, maxLength: 255

                    - `timezone: optional string or null`

                      The [IANA timezone](https://nodatime.org/TimeZones) of the user.

                      minLength: 1, maxLength: 255

                - `BetaWebFetchTool20250910 object`

                  - `type: "web_fetch_20250910"`

                  - `name: "web_fetch"`

                    Name of the tool.

                    This is how the tool will be called by the model and in `tool_use` blocks.

                  - `allowed_callers: optional array of "direct" or "code_execution_20250825" or "code_execution_20260120" or "code_execution_20260521"`

                    - `"direct"`

                    - `"code_execution_20250825"`

                    - `"code_execution_20260120"`

                    - `"code_execution_20260521"`

                  - `allowed_domains: optional array of string or null`

                    List of domains to allow fetching from

                  - `blocked_domains: optional array of string or null`

                    List of domains to block fetching from

                  - `cache_control: optional BetaCacheControlEphemeral or null`

                    Create a cache control breakpoint at this content block.

                  - `citations: optional BetaCitationsConfigParam or null`

                    Citations configuration for fetched documents. Citations are disabled by default.

                    - `enabled: optional boolean`

                  - `defer_loading: optional boolean`

                    If true, tool will not be included in initial system prompt. Only loaded when returned via tool_reference from tool search.

                  - `max_content_tokens: optional number or null`

                    Maximum number of tokens used by including web page text content in the context. The limit is approximate and does not apply to binary content such as PDFs.

                    minimum: 1

                  - `max_uses: optional number or null`

                    Maximum number of times the tool can be used in the API request.

                    minimum: 1

                  - `strict: optional boolean`

                    When true, guarantees schema validation on tool names and inputs

                  - `url_sources: optional BetaWebFetchURLSources or null`

                    Which sources contribute to the set of URLs the tool may fetch. Omitted means every source.

                    - `client_tool_results: optional BetaWebFetchURLSourceAll or BetaWebFetchURLSourceNone or BetaWebFetchURLSourceOnly or BetaWebFetchURLSourceExcept`

                      Which client tools' results contribute fetchable URLs: "all", "none", or an only or except list of client tool names from tools[].

                      - `BetaWebFetchURLSourceAll object`

                        The `url_sources` variant under which a source contributes in
                        full: every result of the tool filter's source, or all user input.

                        - `type: "all"`

                      - `BetaWebFetchURLSourceNone object`

                        The `url_sources` variant under which a source contributes nothing:
                        no result of the tool filter's source, or no user input.

                        - `type: "none"`

                      - `BetaWebFetchURLSourceOnly object`

                        The tool filter variant under which only the named tools' results
                        contribute.

                        - `type: "only"`

                        - `tools: array of BetaWebFetchURLSourceToolReference`

                          - `type: "tool_reference"`

                          - `name: string`

                      - `BetaWebFetchURLSourceExcept object`

                        The tool filter variant under which every result but the named
                        tools' contributes.

                        - `type: "except"`

                        - `tools: array of BetaWebFetchURLSourceToolReference`

                          - `type: "tool_reference"`

                          - `name: string`

                    - `server_tool_results: optional BetaWebFetchURLSourceAll or BetaWebFetchURLSourceNone or BetaWebFetchURLSourceOnly or BetaWebFetchURLSourceExcept`

                      Which server tools' results contribute fetchable URLs: "all", "none", or an only or except list of server tool names from tools[]; only web_search and web_fetch results ever contribute.

                      - `BetaWebFetchURLSourceAll object`

                        The `url_sources` variant under which a source contributes in
                        full: every result of the tool filter's source, or all user input.

                      - `BetaWebFetchURLSourceNone object`

                        The `url_sources` variant under which a source contributes nothing:
                        no result of the tool filter's source, or no user input.

                      - `BetaWebFetchURLSourceOnly object`

                        The tool filter variant under which only the named tools' results
                        contribute.

                      - `BetaWebFetchURLSourceExcept object`

                        The tool filter variant under which every result but the named
                        tools' contributes.

                    - `user_input: optional BetaWebFetchURLSourceAll or BetaWebFetchURLSourceNone`

                      Whether URLs in user messages are fetchable: "all" or "none".

                      - `BetaWebFetchURLSourceAll object`

                        The `url_sources` variant under which a source contributes in
                        full: every result of the tool filter's source, or all user input.

                      - `BetaWebFetchURLSourceNone object`

                        The `url_sources` variant under which a source contributes nothing:
                        no result of the tool filter's source, or no user input.

                - `BetaWebSearchTool20260209 object`

                  - `type: "web_search_20260209"`

                  - `name: "web_search"`

                    Name of the tool.

                    This is how the tool will be called by the model and in `tool_use` blocks.

                  - `allowed_callers: optional array of "direct" or "code_execution_20250825" or "code_execution_20260120" or "code_execution_20260521"`

                    - `"direct"`

                    - `"code_execution_20250825"`

                    - `"code_execution_20260120"`

                    - `"code_execution_20260521"`

                  - `allowed_domains: optional array of string or null`

                    If provided, only these domains will be included in results. Cannot be used alongside `blocked_domains`.

                  - `blocked_domains: optional array of string or null`

                    If provided, these domains will never appear in results. Cannot be used alongside `allowed_domains`.

                  - `cache_control: optional BetaCacheControlEphemeral or null`

                    Create a cache control breakpoint at this content block.

                  - `defer_loading: optional boolean`

                    If true, tool will not be included in initial system prompt. Only loaded when returned via tool_reference from tool search.

                  - `max_uses: optional number or null`

                    Maximum number of times the tool can be used in the API request.

                    minimum: 1

                  - `strict: optional boolean`

                    When true, guarantees schema validation on tool names and inputs

                  - `user_location: optional BetaUserLocation or null`

                    Parameters for the user's location. Used to provide more relevant search results.

                - `BetaWebFetchTool20260209 object`

                  - `type: "web_fetch_20260209"`

                  - `name: "web_fetch"`

                    Name of the tool.

                    This is how the tool will be called by the model and in `tool_use` blocks.

                  - `allowed_callers: optional array of "direct" or "code_execution_20250825" or "code_execution_20260120" or "code_execution_20260521"`

                    - `"direct"`

                    - `"code_execution_20250825"`

                    - `"code_execution_20260120"`

                    - `"code_execution_20260521"`

                  - `allowed_domains: optional array of string or null`

                    List of domains to allow fetching from

                  - `blocked_domains: optional array of string or null`

                    List of domains to block fetching from

                  - `cache_control: optional BetaCacheControlEphemeral or null`

                    Create a cache control breakpoint at this content block.

                  - `citations: optional BetaCitationsConfigParam or null`

                    Citations configuration for fetched documents. Citations are disabled by default.

                  - `defer_loading: optional boolean`

                    If true, tool will not be included in initial system prompt. Only loaded when returned via tool_reference from tool search.

                  - `max_content_tokens: optional number or null`

                    Maximum number of tokens used by including web page text content in the context. The limit is approximate and does not apply to binary content such as PDFs.

                    minimum: 1

                  - `max_uses: optional number or null`

                    Maximum number of times the tool can be used in the API request.

                    minimum: 1

                  - `strict: optional boolean`

                    When true, guarantees schema validation on tool names and inputs

                  - `url_sources: optional BetaWebFetchURLSources or null`

                    Which sources contribute to the set of URLs the tool may fetch. Omitted means every source.

                - `BetaWebFetchTool20260309 object`

                  Web fetch tool with use_cache parameter for bypassing cached content.

                  - `type: "web_fetch_20260309"`

                  - `name: "web_fetch"`

                    Name of the tool.

                    This is how the tool will be called by the model and in `tool_use` blocks.

                  - `allowed_callers: optional array of "direct" or "code_execution_20250825" or "code_execution_20260120" or "code_execution_20260521"`

                    - `"direct"`

                    - `"code_execution_20250825"`

                    - `"code_execution_20260120"`

                    - `"code_execution_20260521"`

                  - `allowed_domains: optional array of string or null`

                    List of domains to allow fetching from

                  - `blocked_domains: optional array of string or null`

                    List of domains to block fetching from

                  - `cache_control: optional BetaCacheControlEphemeral or null`

                    Create a cache control breakpoint at this content block.

                  - `citations: optional BetaCitationsConfigParam or null`

                    Citations configuration for fetched documents. Citations are disabled by default.

                  - `defer_loading: optional boolean`

                    If true, tool will not be included in initial system prompt. Only loaded when returned via tool_reference from tool search.

                  - `max_content_tokens: optional number or null`

                    Maximum number of tokens used by including web page text content in the context. The limit is approximate and does not apply to binary content such as PDFs.

                    minimum: 1

                  - `max_uses: optional number or null`

                    Maximum number of times the tool can be used in the API request.

                    minimum: 1

                  - `strict: optional boolean`

                    When true, guarantees schema validation on tool names and inputs

                  - `url_sources: optional BetaWebFetchURLSources or null`

                    Which sources contribute to the set of URLs the tool may fetch. Omitted means every source.

                  - `use_cache: optional boolean`

                    Whether to use cached content. Set to false to bypass the cache and fetch fresh content. Only set to false when the user explicitly requests fresh content or when fetching rapidly-changing sources.

                - `BetaWebSearchTool20260318 object`

                  - `type: "web_search_20260318"`

                  - `name: "web_search"`

                    Name of the tool.

                    This is how the tool will be called by the model and in `tool_use` blocks.

                  - `allowed_callers: optional array of "direct" or "code_execution_20250825" or "code_execution_20260120" or "code_execution_20260521"`

                    - `"direct"`

                    - `"code_execution_20250825"`

                    - `"code_execution_20260120"`

                    - `"code_execution_20260521"`

                  - `allowed_domains: optional array of string or null`

                    If provided, only these domains will be included in results. Cannot be used alongside `blocked_domains`.

                  - `blocked_domains: optional array of string or null`

                    If provided, these domains will never appear in results. Cannot be used alongside `allowed_domains`.

                  - `cache_control: optional BetaCacheControlEphemeral or null`

                    Create a cache control breakpoint at this content block.

                  - `defer_loading: optional boolean`

                    If true, tool will not be included in initial system prompt. Only loaded when returned via tool_reference from tool search.

                  - `max_uses: optional number or null`

                    Maximum number of times the tool can be used in the API request.

                    minimum: 1

                  - `response_inclusion: optional "full" or "excluded"`

                    How this tool's result blocks appear in the API response when the result was consumed by a completed code_execution call in the same turn. 'full' returns the complete content (default). 'excluded' drops the nested server_tool_use and result block pair entirely. Results from direct calls, or from code_execution calls that paused before completing, are always returned in full so they can be sent back on the next turn.

                    - `"full"`

                    - `"excluded"`

                  - `strict: optional boolean`

                    When true, guarantees schema validation on tool names and inputs

                  - `user_location: optional BetaUserLocation or null`

                    Parameters for the user's location. Used to provide more relevant search results.

                - `BetaWebFetchTool20260318 object`

                  - `type: "web_fetch_20260318"`

                  - `name: "web_fetch"`

                    Name of the tool.

                    This is how the tool will be called by the model and in `tool_use` blocks.

                  - `allowed_callers: optional array of "direct" or "code_execution_20250825" or "code_execution_20260120" or "code_execution_20260521"`

                    - `"direct"`

                    - `"code_execution_20250825"`

                    - `"code_execution_20260120"`

                    - `"code_execution_20260521"`

                  - `allowed_domains: optional array of string or null`

                    List of domains to allow fetching from

                  - `blocked_domains: optional array of string or null`

                    List of domains to block fetching from

                  - `cache_control: optional BetaCacheControlEphemeral or null`

                    Create a cache control breakpoint at this content block.

                  - `citations: optional BetaCitationsConfigParam or null`

                    Citations configuration for fetched documents. Citations are disabled by default.

                  - `defer_loading: optional boolean`

                    If true, tool will not be included in initial system prompt. Only loaded when returned via tool_reference from tool search.

                  - `max_content_tokens: optional number or null`

                    Maximum number of tokens used by including web page text content in the context. The limit is approximate and does not apply to binary content such as PDFs.

                    minimum: 1

                  - `max_uses: optional number or null`

                    Maximum number of times the tool can be used in the API request.

                    minimum: 1

                  - `response_inclusion: optional "full" or "excluded"`

                    How this tool's result blocks appear in the API response when the result was consumed by a completed code_execution call in the same turn. 'full' returns the complete content (default). 'excluded' drops the nested server_tool_use and result block pair entirely. Results from direct calls, or from code_execution calls that paused before completing, are always returned in full so they can be sent back on the next turn.

                    - `"full"`

                    - `"excluded"`

                  - `strict: optional boolean`

                    When true, guarantees schema validation on tool names and inputs

                  - `url_sources: optional BetaWebFetchURLSources or null`

                    Which sources contribute to the set of URLs the tool may fetch. Omitted means every source.

                  - `use_cache: optional boolean`

                    Whether to use cached content. Set to false to bypass the cache and fetch fresh content. Only set to false when the user explicitly requests fresh content or when fetching rapidly-changing sources.

                - `BetaAdvisorTool20260301 object`

                  - `type: "advisor_20260301"`

                  - `model: Model`

                    The model that will complete your prompt.

                    See [models](https://docs.anthropic.com/en/docs/models-overview) for additional details and options.

                    - `"claude-opus-5-6"`

                      Powerful intelligence for coding, knowledge work, and long-running agents

                    - `"claude-sonnet-5-6"`

                      Efficient model for coding and agents

                    - `"claude-fable-5-2"`

                      Built for the most ambitious work in coding, enterprise workflows, and the sciences

                    - `"claude-mythos-5-2"`

                      Built for the most demanding cybersecurity and life sciences research, available through verification programs

                    - `"claude-haiku-5-5"`

                      Fastest model for high-volume, real-time tasks

                    - `"claude-sonnet-5-5"`

                      Efficient model for coding and agents

                    - `"claude-fable-5-1"`

                      Frontier intelligence for ambitious tasks across coding, scientific discovery, and enterprise workflows

                    - `"claude-opus-5-5"`

                      Powerful intelligence for coding, knowledge work, and long-running agents

                    - `"claude-mythos-5-1"`

                      Our most capable model for cybersecurity and biology research, available through trusted access programs

                    - `"claude-sonnet-5"`

                      Efficient model for coding and agents

                    - `"claude-fable-5"`

                      Next generation of intelligence for the hardest knowledge work and coding problems

                    - `"claude-mythos-5"`

                      Most capable model for cybersecurity and biology research

                    - `"claude-opus-5"`

                      Powerful intelligence for long-running agents and coding

                    - `"claude-opus-4-8"`

                      Powerful intelligence for long-running agents and coding

                    - `"claude-opus-4-7"`

                      Powerful intelligence for long-running agents and coding

                    - `"claude-opus-4-6"`

                      Powerful intelligence for long-running agents and coding

                    - `"claude-sonnet-4-6"`

                      Best combination of speed and intelligence

                    - `"claude-haiku-4-5"`

                    - `"claude-haiku-4-5-20251001"`

                    - `"claude-opus-4-5"`

                      **Deprecated**: Will reach end-of-life on January 22, 2027. Please migrate to claude-opus-5-5. Visit https://docs.anthropic.com/en/docs/resources/model-deprecations for more information.

                      Powerful intelligence for long-running agents and coding

                    - `"claude-opus-4-5-20251101"`

                      **Deprecated**: Will reach end-of-life on January 22, 2027. Please migrate to claude-opus-5-5. Visit https://docs.anthropic.com/en/docs/resources/model-deprecations for more information.

                      Powerful intelligence for long-running agents and coding

                    - `string`

                  - `name: "advisor"`

                    Name of the tool.

                    This is how the tool will be called by the model and in `tool_use` blocks.

                  - `allowed_callers: optional array of "direct" or "code_execution_20250825" or "code_execution_20260120" or "code_execution_20260521"`

                    - `"direct"`

                    - `"code_execution_20250825"`

                    - `"code_execution_20260120"`

                    - `"code_execution_20260521"`

                  - `cache_control: optional BetaCacheControlEphemeral or null`

                    Create a cache control breakpoint at this content block.

                  - `caching: optional BetaCacheControlEphemeral or null`

                    Caching for the advisor's own prompt. When set, each advisor call writes a cache entry at the given TTL so subsequent calls in the same conversation read the stable prefix. When omitted, the advisor prompt is not cached.

                  - `defer_loading: optional boolean`

                    If true, tool will not be included in initial system prompt. Only loaded when returned via tool_reference from tool search.

                  - `max_tokens: optional number or null`

                    Bounds the advisor's total output (thinking + text) per call. When the advisor hits this cap, the returned advisor_result or advisor_redacted_result block carries stop_reason='max_tokens', and a truncation note is appended to the advice text the worker model sees (inside the encrypted blob in redacted mode). When set, the API also passes the advisor its remaining-token budget, so the advisor shapes its output toward the cap. When omitted, the advisor model's default output cap applies and the API doesn't pass a budget.

                    minimum: 1024

                  - `max_uses: optional number or null`

                    Maximum number of times the tool can be used in the API request.

                    minimum: 1

                  - `strict: optional boolean`

                    When true, guarantees schema validation on tool names and inputs

                - `BetaToolSearchToolBM25_20251119 object`

                  - `type: "tool_search_tool_bm25_20251119" or "tool_search_tool_bm25"`

                    - `"tool_search_tool_bm25_20251119"`

                    - `"tool_search_tool_bm25"`

                  - `name: "tool_search_tool_bm25"`

                    Name of the tool.

                    This is how the tool will be called by the model and in `tool_use` blocks.

                  - `allowed_callers: optional array of "direct" or "code_execution_20250825" or "code_execution_20260120" or "code_execution_20260521"`

                    - `"direct"`

                    - `"code_execution_20250825"`

                    - `"code_execution_20260120"`

                    - `"code_execution_20260521"`

                  - `cache_control: optional BetaCacheControlEphemeral or null`

                    Create a cache control breakpoint at this content block.

                  - `defer_loading: optional boolean`

                    If true, tool will not be included in initial system prompt. Only loaded when returned via tool_reference from tool search.

                  - `strict: optional boolean`

                    When true, guarantees schema validation on tool names and inputs

                - `BetaToolSearchToolRegex20251119 object`

                  - `type: "tool_search_tool_regex_20251119" or "tool_search_tool_regex"`

                    - `"tool_search_tool_regex_20251119"`

                    - `"tool_search_tool_regex"`

                  - `name: "tool_search_tool_regex"`

                    Name of the tool.

                    This is how the tool will be called by the model and in `tool_use` blocks.

                  - `allowed_callers: optional array of "direct" or "code_execution_20250825" or "code_execution_20260120" or "code_execution_20260521"`

                    - `"direct"`

                    - `"code_execution_20250825"`

                    - `"code_execution_20260120"`

                    - `"code_execution_20260521"`

                  - `cache_control: optional BetaCacheControlEphemeral or null`

                    Create a cache control breakpoint at this content block.

                  - `defer_loading: optional boolean`

                    If true, tool will not be included in initial system prompt. Only loaded when returned via tool_reference from tool search.

                  - `strict: optional boolean`

                    When true, guarantees schema validation on tool names and inputs

                - `BetaMCPToolset object`

                  Configuration for a group of tools from an MCP server.

                  Allows configuring enabled status and defer_loading for all tools
                  from an MCP server, with optional per-tool overrides.

                  - `type: "mcp_toolset"`

                  - `mcp_server_name: string`

                    Name of the MCP server to configure tools for

                    minLength: 1, maxLength: 255

                  - `cache_control: optional BetaCacheControlEphemeral or null`

                    Create a cache control breakpoint at this content block.

                  - `configs: optional map[BetaMCPToolConfig] or null`

                    Configuration overrides for specific tools, keyed by tool name

                    - `defer_loading: optional boolean`

                    - `enabled: optional boolean`

                  - `default_config: optional BetaMCPToolDefaultConfig`

                    Default configuration applied to all tools from this server

                    - `defer_loading: optional boolean`

                    - `enabled: optional boolean`

                  - `tools: optional array of BetaMCPToolParam or null`

                    The server's tool listing, pinned: when present, the server is not asked for its tools before sampling and exactly these entries, with `default_config` and `configs` applied, are the toolset's tools. Copy it from the `mcp_tool_listing` block of an earlier response.

                    - `input_schema: map[unknown]`

                      The tool's input schema as the MCP server lists it, verbatim.

                    - `name: string`

                      The tool's name as the MCP server lists it (not prefixed with the server name).

                      minLength: 1

                    - `description: optional string or null`

                      The tool's description as the MCP server lists it.

                - `BetaWaitTool20261101 object`

                  The tool that the model calls when it has nothing to do until a running
                  tool call has a result.

                  Declare it from the first request of a conversation, so that `tools` does not
                  change midway. A request must declare it once `messages` holds a `tool_result`
                  whose `status` is `running`, or a later result for the same call.

                  The API does not wait. After a `wait` call, send your next request when a
                  result is ready, or when any `timeout_seconds` in the `wait` call's input or
                  your `max_wait_seconds` has passed. In that request, answer the `wait` call
                  with a `tool_result` of its own, and send each ready result as a `tool_result`
                  with the `tool_use_id` of the call that it belongs to.

                  - `type: "wait_20261101"`

                  - `name: "wait"`

                    Name of the tool.

                    This is how the tool will be called by the model and in `tool_use` blocks.

                  - `cache_control: optional BetaCacheControlEphemeral or null`

                    Create a cache control breakpoint at this content block.

                  - `max_wait_seconds: optional number`

                    The longest that one wait may last, in seconds. The model is told this limit. The API does not enforce it, so your code must end the wait.

                    minimum: 1, maximum: 86400

        - `BetaResponseToolRemovalBlock object`

          An entry of a `compaction` block's `tool_changes`: a tool of the
          request's `tools` (or an MCP tool or toolset) that the compacted range
          withdrew. Send it back unchanged.

          - `type: "tool_removal"`

            default: tool_removal

          - `tool: BetaResponseToolChangeToolReference or BetaResponseToolChangeMCPToolReference or BetaResponseToolChangeMCPToolsetReference`

            A reference to the withdrawn `tools` entry, MCP tool or MCP toolset.

            - `BetaResponseToolChangeToolReference object`

              Reference to a single tool, by the name the model uses to call it, as
              a `compaction` block's `tool_changes` entry reports it: a tool
              declared in `tools` or defined by an earlier `tool_addition` block.
              Send it back unchanged with the block.

            - `BetaResponseToolChangeMCPToolReference object`

              Reference to a single MCP tool, by its server and its name on that
              server, as a `compaction` block's `tool_changes` entry reports it.
              Send it back unchanged with the block.

            - `BetaResponseToolChangeMCPToolsetReference object`

              Reference to every tool in the named MCP server's toolset, as a
              `compaction` block's `tool_changes` entry reports it. Send it back
              unchanged with the block.

    - `BetaFallbackBlock object`

      Marks the point in `content` where one model's output gives way to the next.

      One block appears per hop where a preceding model actually ran this turn and
      declined. A turn where no preceding model ran and declined has no such
      boundary and carries no block — the signal for whether a fallback model
      served the response is the presence of a `fallback_message` entry in
      `usage.iterations`, not this block.

      The block is treated like a server-tool content block for streaming: it
      arrives via the standard `content_block_start` / `content_block_stop`
      pair and carries no deltas.

      - `type: "fallback"`

        default: fallback

      - `from: BetaFallbackInfo`

        The model whose output ends at this point — the model that declined at this hop. When the declining hop is the requested model, its `model` echoes the top-level `model` string the caller sent (alias or canonical); when the declining hop is a fallback model, its `model` is that model's canonical id.

        - `model: Model`

          The model that will complete your prompt.

          See [models](https://docs.anthropic.com/en/docs/models-overview) for additional details and options.

      - `to: BetaFallbackInfo`

        The fallback model producing the content that follows this block. Its `model` is always the canonical id.

      - `trigger: BetaFallbackRefusalTrigger`

        What caused the `from` model to hand over at this hop.

        - `type: "refusal"`

          default: refusal

        - `category: "cyber" or "bio" or "frontier_llm" or 3 more or null`

          The policy category that triggered the `from` model's refusal at this hop. `null` when the refusal doesn't map to a named category. Same vocabulary as `stop_details.category`.

          - `"cyber"`

            The request could enable cyber harm, such as malware or exploit development. Benign cybersecurity work can also trigger this category.

          - `"bio"`

            The request could enable biological harm, such as dangerous lab methods. Beneficial life sciences work can also trigger this category.

          - `"frontier_llm"`

            The request may involve work that could speed up frontier AI development. Adjacent AI research work can also trigger this category.

          - `"reasoning_extraction"`

            The request asks the model to reproduce its internal reasoning in the response text. To get reasoning in a structured form instead, use [adaptive thinking](https://platform.claude.com/docs/en/build-with-claude/adaptive-thinking?sdk=http).

          - `"general_harms"`

            The request could be related to an area that was determined as harmful. Benign work might sometimes trigger this category.

          - `"cryptanalysis"`

            The request could help with research aimed at breaking widely used cryptography deployed in real-world systems, including legacy or deprecated schemes, or at solving the math problems that this cryptography relies on. Benign math and cybersecurity work can also trigger this category.

    - `BetaMCPToolListingBlock object`

      The tool listing the server fetched from an MCP server while producing
      this response. Send the assistant message back unchanged, this block
      included, so later requests use this listing instead of asking the MCP
      server again.

      - `type: "mcp_tool_listing"`

        default: mcp_tool_listing

      - `mcp_server_name: string`

      - `tools: array of BetaMCPTool`

        - `input_schema: map[unknown]`

        - `name: string`

        - `description: optional string`

  - `context_management: BetaContextManagementResponse or null`

    Context management response.

    Information about context management strategies applied during the request.

    - `applied_edits: array of BetaClearToolUses20250919EditResponse or BetaClearThinking20251015EditResponse`

      List of context management edits that were applied.

      - `BetaClearToolUses20250919EditResponse object`

        - `type: "clear_tool_uses_20250919"`

          The type of context management edit applied.

          default: clear_tool_uses_20250919

        - `cleared_input_tokens: number`

          Number of input tokens cleared by this edit.

          minimum: 0

        - `cleared_tool_uses: number`

          Number of tool uses that were cleared.

          minimum: 0

      - `BetaClearThinking20251015EditResponse object`

        - `type: "clear_thinking_20251015"`

          The type of context management edit applied.

          default: clear_thinking_20251015

        - `cleared_input_tokens: number`

          Number of input tokens cleared by this edit.

          minimum: 0

        - `cleared_thinking_turns: number`

          Number of thinking turns that were cleared.

          minimum: 0

  - `diagnostics: BetaDiagnostics or null`

    Request-level diagnostics. `null` when the request did not supply `diagnostics`, or when it did and no prompt-cache divergence was detected.

    - `cache_miss_reason: BetaCacheMissReason or null`

      Explains why the prompt cache could not fully reuse the prefix from the request identified by `diagnostics.previous_message_id`. `null` means diagnosis is still pending — the response was serialized before the background comparison completed.

      - `BetaCacheMissModelChanged object`

        A `cache_miss_reason` for a request whose `model` or `speed` differs from the previous request's.

        See the [cache diagnostics guide](https://platform.claude.com/docs/en/build-with-claude/cache-diagnostics?sdk=http#cache-miss-reason-types) to learn what to change for each reason.

        - `type: "model_changed"`

          default: model_changed

        - `cache_missed_input_tokens: number`

          Approximate number of input tokens that would have been read from cache had the prefix matched the previous request.

      - `BetaCacheMissSystemChanged object`

        A `cache_miss_reason` for a request whose `system` differs from the previous request's.

        See the [cache diagnostics guide](https://platform.claude.com/docs/en/build-with-claude/cache-diagnostics?sdk=http#cache-miss-reason-types) to learn what to change for each reason.

        - `type: "system_changed"`

          default: system_changed

        - `cache_missed_input_tokens: number`

          Approximate number of input tokens that would have been read from cache had the prefix matched the previous request.

      - `BetaCacheMissToolsChanged object`

        A `cache_miss_reason` for a request whose `tools` differ from the previous request's, for example because tools were added, removed, or reordered.

        See the [cache diagnostics guide](https://platform.claude.com/docs/en/build-with-claude/cache-diagnostics?sdk=http#cache-miss-reason-types) to learn what to change for each reason.

        - `type: "tools_changed"`

          default: tools_changed

        - `cache_missed_input_tokens: number`

          Approximate number of input tokens that would have been read from cache had the prefix matched the previous request.

      - `BetaCacheMissMessagesChanged object`

        A `cache_miss_reason` for a request whose `messages` differ from the previous request's in an earlier entry, instead of only having entries appended. The `model`, `system`, and `tools` match.

        See the [cache diagnostics guide](https://platform.claude.com/docs/en/build-with-claude/cache-diagnostics?sdk=http#cache-miss-reason-types) to learn what to change for each reason.

        - `type: "messages_changed"`

          default: messages_changed

        - `cache_missed_input_tokens: number`

          Approximate number of input tokens that would have been read from cache had the prefix matched the previous request.

      - `BetaCacheMissPreviousMessageNotFound object`

        A `cache_miss_reason` for when the API doesn't have a stored record of the request that `diagnostics.previous_message_id` references.

        This doesn't mean that this request changed.

        See the [cache diagnostics guide](https://platform.claude.com/docs/en/build-with-claude/cache-diagnostics?sdk=http#cache-miss-reason-types) to learn what to change for each reason.

        - `type: "previous_message_not_found"`

          default: previous_message_not_found

      - `BetaCacheMissUnavailable object`

        A `cache_miss_reason` for when the API can't give a diagnosis. The request itself was processed normally.

        This includes a request whose `model`, `system`, and `tools` match the previous request's but whose other prompt-affecting parameters, such as `thinking` or `tool_choice`, differ.

        See the [cache diagnostics guide](https://platform.claude.com/docs/en/build-with-claude/cache-diagnostics?sdk=http#cache-miss-reason-types) to learn what to change for each reason.

        - `type: "unavailable"`

          default: unavailable

  - `model: Model`

    The model that will complete your prompt.

    See [models](https://docs.anthropic.com/en/docs/models-overview) for additional details and options.

  - `role: "assistant"`

    Conversational role of the generated message.

    This will always be `"assistant"`.

    default: assistant

  - `stop_details: BetaStopDetails or null`

    Structured information about why model output stopped.

    This is `null` when the `stop_reason` has no additional detail to report.

    - `BetaRefusalStopDetails object`

      Structured information about a refusal.

      - `type: "refusal"`

        default: refusal

      - `category: "cyber" or "bio" or "frontier_llm" or 3 more or null`

        The policy category that triggered the refusal.

        `null` when the refusal doesn't map to a named category.

        - `"cyber"`

          The request could enable cyber harm, such as malware or exploit development. Benign cybersecurity work can also trigger this category.

        - `"bio"`

          The request could enable biological harm, such as dangerous lab methods. Beneficial life sciences work can also trigger this category.

        - `"frontier_llm"`

          The request may involve work that could speed up frontier AI development. Adjacent AI research work can also trigger this category.

        - `"reasoning_extraction"`

          The request asks the model to reproduce its internal reasoning in the response text. To get reasoning in a structured form instead, use [adaptive thinking](https://platform.claude.com/docs/en/build-with-claude/adaptive-thinking?sdk=http).

        - `"general_harms"`

          The request could be related to an area that was determined as harmful. Benign work might sometimes trigger this category.

        - `"cryptanalysis"`

          The request could help with research aimed at breaking widely used cryptography deployed in real-world systems, including legacy or deprecated schemes, or at solving the math problems that this cryptography relies on. Benign math and cybersecurity work can also trigger this category.

      - `explanation: string or null`

        Human-readable explanation of the refusal.

        This text is not guaranteed to be stable. `null` when no explanation is available for the category.

      - `fallback_credit_token: string or null`

        Opaque code that refunds the cache-miss cost when retrying this refused
        request on the fallback model. Pass it as `fallback_credit_token` on the
        retry request. Expires 5 minutes after the refusal.

        The retry is sent either with the same request body (`system`, `messages`,
        `tools`, and other render-shaping fields), or with the same body plus one
        appended `assistant` message whose content is the partial text (with any
        trailing whitespace stripped from the final text block) and paired
        server-tool blocks from this refusal — which also authorizes that
        appended turn as an assistant-prefill continuation on models that otherwise
        disallow prefill. A token minted mid-server-tool-loop whose partial content
        was continuable may only be redeemed the second way — if a same-body retry
        is rejected with a 400 saying the token must be redeemed by continuing the
        partial response, retry the second way instead. Either way: same workspace,
        same platform; a mismatch is a 400. Resending a token for an already-warm
        prefix is permitted but yields no additional credit.

        `null` when the refused model isn't eligible for a fallback credit.

      - `fallback_has_prefill_claim: boolean or null`

        Whether the accompanying `fallback_credit_token` may be redeemed with the
        appended-assistant retry form. Only set when `fallback_credit_token` is
        present.

        `true`: retry by resending the same request body plus one appended
        `assistant` message whose content is this response's `content` with any
        trailing whitespace stripped from the final text block and unpaired
        `tool_use` blocks omitted (the same appended-turn shape described on
        `fallback_credit_token`), with the token attached. `false`: retry by
        resending the original request body unchanged, with the token attached —
        the appended-assistant form is not available for this refusal (no
        continuable partial content, or the request uses `output_format` or a
        `tool_choice` that forces tool use). One exception: when the request used
        `output_format` or a forced `tool_choice` and the refusal arrived after
        server tools (including MCP connector tools) had already executed, the
        token may not be redeemable by either retry form; if the exact-body retry
        is then rejected with a 400 saying the token must be redeemed by
        continuing the partial response, discard the token and retry without it.

        Advisory: if an appended-assistant retry is rejected with a 400 despite
        `true`, fall back to resending the original request body with the token.

      - `recommended_model: string or null`

        The server's suggested retry target for this refusal. Populated when a fallback attempt could not be made (the fallback model's rate limit was exhausted, or it was overloaded); names the fallback model the caller can retry directly. Null otherwise.

      - `resumption: BetaRefusalStopDetailsResumption or null`

        Whether another model can take over the turn with a token. `null` when the request does not enable `resumption`. When it is set, `fallback_credit_token` and `fallback_has_prefill_claim` are `null`.

        - `BetaResumptionAvailableOnOtherModel object`

          This refusal has a token for another model.

          - `type: "available_on_other_model"`

            default: available_on_other_model

          - `token: string`

            Opaque token that lets another model take over the turn. Send the request again with `model` set to a permitted fallback target of the model that refused, without `fallbacks`, and with `resumption` set to `{"type": "enabled", "token": "..."}`, using this value as the token. To continue the turn, end `messages` in all of the complete blocks of the turn. To start again, send none of them. The token expires 5 minutes after the refusal.

        - `BetaResumptionUnavailable object`

          This stop has no token.

          - `type: "unavailable"`

            default: unavailable

    - `BetaPauseStopDetails object`

      The server paused the turn. The caller continues it by sending the request again with the response's content at the end of `messages` in an `assistant` message. That request also sends the token, or disables `resumption`.

      - `type: "pause_turn"`

        default: pause_turn

      - `resumption: BetaStopDetailsResumption`

        Whether this stop has a token.

        - `BetaResumptionAvailable object`

          This stop has a token.

          - `type: "available"`

            default: available

          - `token: string`

            Opaque token that continues the turn. Send the request again with the response's content at the end of `messages` in an `assistant` message, and `resumption` set to `{"type": "enabled", "token": "..."}`, using this value as the token.

            Store the token and send it back unchanged, within 24 hours. It can be far larger than the rest of the response, and its size and encoding can change.

        - `BetaResumptionUnavailable object`

          This stop has no token.

    - `BetaMaxTokensStopDetails object`

      The response reached `max_tokens`.

      - `type: "max_tokens"`

        default: max_tokens

      - `resumption: BetaStopDetailsResumption`

        Whether this stop has a token.

    - `BetaServerTimeoutStopDetails object`

      The response reached the server timeout.

      - `type: "server_timeout"`

        default: server_timeout

      - `resumption: BetaStopDetailsResumption`

        Whether this stop has a token.

    - `BetaEndTurnStopDetails object`

      The model reached a natural stopping point.

      - `type: "end_turn"`

        default: end_turn

    - `BetaToolUseStopDetails object`

      The model called one or more tools.

      - `type: "tool_use"`

        default: tool_use

    - `BetaStopSequenceStopDetails object`

      The model wrote a stop sequence.

      - `type: "stop_sequence"`

        default: stop_sequence

    - `BetaCompactionStopDetails object`

      The server compacted the conversation.

      - `type: "compaction"`

        default: compaction

    - `BetaModelContextWindowExceededStopDetails object`

      The turn filled the model's context window.

      - `type: "model_context_window_exceeded"`

        default: model_context_window_exceeded

    - `BetaSchemaEnforcementFailedStopDetails object`

      The model's output didn't match your schema.

      - `type: "schema_enforcement_failed"`

        default: schema_enforcement_failed

  - `stop_reason: BetaStopReason or null`

    The reason the response stopped.

    Possible values:

    * `"end_turn"`: The model reached a natural stopping point.
    * `"max_tokens"`: The response reached your `max_tokens` limit or the model's maximum.
    * `"stop_sequence"`: The model generated one of your `stop_sequences`.
    * `"tool_use"`: The model called one or more tools.
    * `"pause_turn"`: The API paused a long-running turn. To continue, send the response back as-is in another request.
    * `"refusal"`: Streaming classifiers intervened to handle a possible policy violation.
    * `"model_context_window_exceeded"`: The model reached its context window limit.
    * `"schema_enforcement_failed"`: The model's output didn't match the schema of your output format or strict tool. Discard the response, and don't run its tool calls.

    This value is null only in the `message_start` event of a streaming response.

    - `"end_turn"`

    - `"max_tokens"`

    - `"stop_sequence"`

    - `"tool_use"`

    - `"pause_turn"`

    - `"server_timeout"`

    - `"compaction"`

    - `"refusal"`

    - `"model_context_window_exceeded"`

    - `"schema_enforcement_failed"`

  - `stop_sequence: string or null`

    Which custom stop sequence was generated, if any.

    This value will be a non-null string if one of your custom stop sequences was generated.

  - `usage: BetaUsage`

    Billing and rate-limit usage.

    Anthropic's API bills and rate-limits by token counts, as tokens represent the underlying cost to our systems.

    Under the hood, the API transforms requests into a format suitable for the model. The model's output then goes through a parsing stage before becoming an API response. As a result, the token counts in `usage` will not match one-to-one with the exact visible content of an API request or response.

    For example, `output_tokens` will be non-zero, even for an empty string response from Claude.

    Total input tokens in a request is the summation of `input_tokens`, `cache_creation_input_tokens`, and `cache_read_input_tokens`.

    - `cache_creation: BetaCacheCreation or null`

      Breakdown of cached tokens by TTL

      - `ephemeral_1h_input_tokens: number`

        The number of input tokens used to create the 1 hour cache entry.

        default: 0, minimum: 0

      - `ephemeral_5m_input_tokens: number`

        The number of input tokens used to create the 5 minute cache entry.

        default: 0, minimum: 0

    - `cache_creation_input_tokens: number or null`

      The number of input tokens used to create the cache entry.

      minimum: 0

    - `cache_read_input_tokens: number or null`

      The number of input tokens read from the cache.

      minimum: 0

    - `fallback_credit: BetaFallbackCreditUsage or null`

      Outcome of the `fallback_credit_token` presented on this request.

      Present on every response to a non-batch request that carried a
      `fallback_credit_token`, in either redemption mode; absent otherwise (batch
      items accept and ignore the token and carry no outcome object).

      - `status: BetaFallbackCreditRedeemed or BetaFallbackCreditNotApplied`

        Whether the fallback-credit reprice was applied to this response's billing.

        A union discriminated on `type`. `redeemed`: the retry is billed as if
        the conversation had been on the retry model all along — including when the
        resulting shift is zero because there was nothing to move. `not_applied`:
        no reprice was applied; the arm's `reason` says why.

        - `BetaFallbackCreditRedeemed object`

          The reprice was applied: the retry is billed as if the conversation
          had been on the retry model all along.

          - `type: "redeemed"`

            default: redeemed

        - `BetaFallbackCreditNotApplied object`

          No reprice was applied; `reason` says why.

          - `type: "not_applied"`

            default: not_applied

          - `reason: "body_mismatch" or "continuation_excluded" or "continuation_only" or 9 more`

            Why the reprice was not applied.

            A closed enum; additions to the redemption-check vocabulary arrive as
            deliberate schema updates.

            - `"body_mismatch"`

            - `"continuation_excluded"`

            - `"continuation_only"`

            - `"expired"`

            - `"invalid_target_model"`

            - `"not_enabled"`

            - `"reprice_unavailable"`

            - `"temporarily_unavailable"`

            - `"variant_fields_present"`

            - `"wrong_organization"`

            - `"wrong_platform"`

            - `"wrong_workspace"`

          - `remove_to_redeem: optional array of string or null`

            Request fields to remove before retrying, so the retry can redeem this
            token.

            Present exactly when `reason` is `variant_fields_present` — never null,
            never an empty array; absent otherwise. Fields are named only from your own request, and only after
            the sealed variant hash matched. A served best-effort retry has already
            been billed at normal price; nothing redeems retroactively, but a corrected
            re-send inside the token's five-minute window can still redeem.

    - `inference_geo: string or null`

      The geographic region where inference was performed for this request.

    - `input_tokens: number`

      The number of input tokens which were used.

      minimum: 0

    - `iterations: BetaIterationsUsage or null`

      Per-iteration token usage breakdown.

      Each entry represents one sampling iteration, with its own input/output token counts and cache statistics, discriminated by `type`. For `message` entries (model sampling iterations, such as the turns of a server-side tool use loop), this allows you to:

      - Calculate the context window size from the last `message` entry
      - Understand token accumulation across server-side tool use loops

      A `compaction` entry reports the token usage of the compaction operation itself — the server-side request that summarizes the context being closed — NOT the size of the context that was compacted away, and its token counts can be much smaller than that closed context (for example, a compaction that closes a ~200k-token context can report only a few thousand tokens). Do not derive the context window size from a `compaction` entry, even when it is the last entry. A `compaction` entry's tokens are not included in the top-level `usage` fields. When an input-token trigger is in effect (the default — 150,000 tokens unless configured otherwise), each `compaction` entry closes a context that had reached at least that threshold, though the context can exceed it by the final iteration's output and tool results.

      - `BetaMessageIterationUsage object`

        Token usage for a sampling iteration.

        - `type: "message"`

          Usage for a sampling iteration

          default: message

        - `cache_creation: BetaCacheCreation or null`

          Breakdown of cached tokens by TTL

        - `cache_creation_input_tokens: number`

          The number of input tokens used to create the cache entry.

          default: 0, minimum: 0

        - `cache_read_input_tokens: number`

          The number of input tokens read from the cache.

          default: 0, minimum: 0

        - `input_tokens: number`

          The number of input tokens which were used.

          minimum: 0

        - `model: Model or null`

          The model that will complete your prompt.

          See [models](https://docs.anthropic.com/en/docs/models-overview) for additional details and options.

        - `output_tokens: number`

          The number of output tokens which were used.

          minimum: 0

      - `BetaCompactionIterationUsage object`

        Token usage for a compaction iteration.

        - `type: "compaction"`

          Usage for a compaction iteration

          default: compaction

        - `cache_creation: BetaCacheCreation or null`

          Breakdown of cached tokens by TTL

        - `cache_creation_input_tokens: number`

          The number of input tokens used to create the cache entry.

          default: 0, minimum: 0

        - `cache_read_input_tokens: number`

          The number of input tokens read from the cache.

          default: 0, minimum: 0

        - `input_tokens: number`

          The number of input tokens which were used.

          minimum: 0

        - `output_tokens: number`

          The number of output tokens which were used.

          minimum: 0

      - `BetaAdvisorMessageIterationUsage object`

        Token usage for an advisor sub-inference iteration.

        - `type: "advisor_message"`

          Usage for an advisor sub-inference iteration

          default: advisor_message

        - `cache_creation: BetaCacheCreation or null`

          Breakdown of cached tokens by TTL

        - `cache_creation_input_tokens: number`

          The number of input tokens used to create the cache entry.

          default: 0, minimum: 0

        - `cache_read_input_tokens: number`

          The number of input tokens read from the cache.

          default: 0, minimum: 0

        - `input_tokens: number`

          The number of input tokens which were used.

          minimum: 0

        - `model: Model`

          The model that will complete your prompt.

          See [models](https://docs.anthropic.com/en/docs/models-overview) for additional details and options.

        - `output_tokens: number`

          The number of output tokens which were used.

          minimum: 0

      - `BetaFallbackMessageIterationUsage object`

        Token usage for the fallback-model attempt of a server-side fallback request.

        The terminal entry of a fallback-served turn: when a fallback hop's
        output is the returned message, the entry for the iteration that
        completed it carries this type in place of `message`. A declined hop
        and the serving hop's earlier tool-loop iterations produce `message`
        entries. Whether a fallback model served the response is signalled by
        the presence of this entry in `usage.iterations`.

        - `type: "fallback_message"`

          Usage for the fallback-model attempt that served the response

          default: fallback_message

        - `cache_creation: BetaCacheCreation or null`

          Breakdown of cached tokens by TTL

        - `cache_creation_input_tokens: number`

          The number of input tokens used to create the cache entry.

          default: 0, minimum: 0

        - `cache_read_input_tokens: number`

          The number of input tokens read from the cache.

          default: 0, minimum: 0

        - `input_tokens: number`

          The number of input tokens which were used.

          minimum: 0

        - `model: Model`

          The model that will complete your prompt.

          See [models](https://docs.anthropic.com/en/docs/models-overview) for additional details and options.

        - `output_tokens: number`

          The number of output tokens which were used.

          minimum: 0

    - `output_tokens: number`

      The number of output tokens which were used.

      minimum: 0

    - `output_tokens_details: BetaOutputTokensDetails or null`

      Breakdown of output tokens by category.

      `output_tokens` remains the inclusive, authoritative total used for billing.
      This object provides a read-only decomposition for observability — for example,
      how many of the billed output tokens were spent on internal reasoning that may
      have been summarized before being returned to you.

      - `thinking_tokens: number`

        Number of output tokens the model generated as internal reasoning, including
        the thinking-block delimiter tokens.

        Reflects the raw reasoning the model produced, not the (possibly shorter)
        summarized thinking text returned in the response body. It may differ from the model's exact
        generation count by a small number of tokens. Always ≤ `output_tokens`;
        `output_tokens - thinking_tokens` approximates the non-reasoning output.

        default: 0, minimum: 0

    - `server_tool_use: BetaServerToolUsage or null`

      The number of server tool requests.

      - `web_fetch_requests: number`

        The number of web fetch tool requests.

        default: 0, minimum: 0

      - `web_search_requests: number`

        The number of web search tool requests.

        default: 0, minimum: 0

    - `service_tier: "standard" or "priority" or "batch" or null`

      If the request used the priority, standard, or batch tier.

      - `"standard"`

      - `"priority"`

      - `"batch"`

    - `speed: "standard" or "fast" or null`

      The inference speed mode used for this request.

      - `"standard"`

      - `"fast"`

  - `incomplete_content: optional array of BetaIncompleteContentBlock`

    The block that was left out of `content` because the response stopped before the block finished. `[]` when no block was left out or the block is not shown, and in `message_start`: a streaming client builds the list from the block that closes with `incomplete: true`. Do not send an item back in a request.

    - `BetaIncompleteTextBlock object`

      - `type: "incomplete_text"`

        default: incomplete_text

      - `citations: array of BetaTextCitation or null`

        - `BetaCitationCharLocation object`

        - `BetaCitationPageLocation object`

        - `BetaCitationContentBlockLocation object`

        - `BetaCitationsWebSearchResultLocation object`

        - `BetaCitationSearchResultLocation object`

      - `text: string`

    - `BetaIncompleteThinkingBlock object`

      - `type: "incomplete_thinking"`

        default: incomplete_thinking

      - `thinking: string`

    - `BetaIncompleteToolUseBlock object`

      - `type: "incomplete_tool_use"`

        default: incomplete_tool_use

      - `name: string`

      - `partial_json: string`

        The input so far. It can be empty, and it can be invalid JSON.

      - `tool_use_id: string`

      - `toolset_name: string or null`

      - `caller: optional BetaToolUseCaller`

        Which party invoked the tool call: the model directly, or a server tool on its behalf.

        - `BetaDirectCaller object`

          Tool invocation directly from the model.

        - `BetaServerToolCaller object`

          Tool invocation generated by a server-side tool.

        - `BetaServerToolCaller20260120 object`

    - `BetaIncompleteServerToolUseBlock object`

      - `type: "incomplete_server_tool_use"`

        default: incomplete_server_tool_use

      - `name: string`

      - `partial_json: string`

        The input so far. It can be empty, and it can be invalid JSON.

      - `tool_use_id: string`

      - `caller: optional BetaToolUseCaller`

        Which party invoked the tool call: the model directly, or a server tool on its behalf.

    - `BetaIncompleteMCPToolUseBlock object`

      - `type: "incomplete_mcp_tool_use"`

        default: incomplete_mcp_tool_use

      - `name: string`

      - `partial_json: string`

        The input so far. It can be empty, and it can be invalid JSON.

      - `server_name: string`

      - `tool_use_id: string`

  - `input_transformations: optional array of BetaInputTransformation or null`

    Changes the API made to the request's input before showing it to the model,
    and blocks that failed a binding check but were left unchanged: one entry per
    block, in request order. Two entry types today. `thinking_dropped` — a
    `thinking`, `redacted_thinking` or `connector_text` block from the request's
    `messages` that was removed from the prompt instead of being shown to the
    model because it failed a binding check. `thinking_mismatch_allowed` — a
    `thinking` or `redacted_thinking` block that failed the conversation check
    (the conversation before it differs from the one it was created in, or it
    carries no record of one on a model that requires it) and was shown to the
    model all the same, because that check is not enforced for this request.
    More entry types may be added over time; ignore types you do not recognize.

    Requires `anthropic-beta: thinking-binding-controls-2026-08-01`. With this
    header, models that support extended thinking always return this array, even
    if it's empty (`[]`). Without the header, the API can still remove blocks but
    won't report them. Removed blocks don't count toward `usage.input_tokens`;
    blocks left in place do. When streaming, the array arrives in `message_start`.
    If a `message_delta` event sends the array again, use the last copy. After a
    mid-stream server-side model fallback, that copy lists the entries for the
    model that served the response.

    - `BetaThinkingDroppedInputTransformation object`

      - `type: "thinking_dropped"`

        Always `thinking_dropped` for this entry type.

        default: thinking_dropped

      - `path: string`

        Where the removed block was in your request, as `messages.{i}.content.{j}`:
        `i` indexes the `messages` array you sent and `j` that message's `content`
        array — the same form error messages use.

      - `reason: "model_binding_mismatch" or "prefix_binding_mismatch" or "organization_binding_mismatch" or "end_user_binding_mismatch"`

        Which binding check removed the block: `model_binding_mismatch` — it was
        created by a model whose reasoning the requested model may not read;
        `prefix_binding_mismatch` — the conversation before it differs from the
        conversation it was created in (the rest of that turn's consecutive thinking
        blocks are removed with it, each with this reason);
        `organization_binding_mismatch` — it was created under a different
        organization (an Anthropic organization, AWS account or Google Cloud project)
        and this organization is not one of its additional organizations;
        `end_user_binding_mismatch` — it was created for a different end user, or
        was removed by the consumer-organization binding. A block that would fail
        several checks reports one reason, in this order of precedence:
        `organization_binding_mismatch`, `end_user_binding_mismatch`,
        `model_binding_mismatch`, `prefix_binding_mismatch`.

        - `"model_binding_mismatch"`

        - `"prefix_binding_mismatch"`

        - `"organization_binding_mismatch"`

        - `"end_user_binding_mismatch"`

    - `BetaThinkingMismatchAllowedInputTransformation object`

      - `type: "thinking_mismatch_allowed"`

        Always `thinking_mismatch_allowed` for this entry type.

        default: thinking_mismatch_allowed

      - `path: string`

        Where the block is in your request, as `messages.{i}.content.{j}`:
        `i` indexes the `messages` array you sent and `j` that message's `content`
        array — the same form error messages use.

      - `reason: "model_binding_mismatch" or "prefix_binding_mismatch" or "organization_binding_mismatch" or "end_user_binding_mismatch"`

        Which binding check the block failed; the block was shown to the model all
        the same. Always `prefix_binding_mismatch` today — the conversation before
        the block differs from the conversation it was created in, or the block
        carries no record of one on a model that requires it. Were the check
        enforced for this request, the block would have been removed or the request
        rejected (`thinking.block_binding.prefix_mismatch_behavior`). A removal also
        takes the rest of that turn's consecutive thinking blocks, whereas here each
        block is checked on its own, so `thinking_mismatch_allowed` entries are a
        lower bound on what enforcement would remove.

        - `"model_binding_mismatch"`

        - `"prefix_binding_mismatch"`

        - `"organization_binding_mismatch"`

        - `"end_user_binding_mismatch"`

### Beta Message Content Param

- `BetaMessageContentParam = string or array of BetaContentBlockParam`

  - `string`

  - `array of BetaContentBlockParam`

    - `BetaTextBlockParam object`

      - `type: "text"`

      - `text: string`

        minLength: 1

      - `cache_control: optional BetaCacheControlEphemeral or null`

        Create a cache control breakpoint at this content block.

        - `type: "ephemeral"`

        - `ttl: optional "5m" or "1h"`

          The time-to-live for the cache control breakpoint.

          This may be one the following values:

          - `5m`: 5 minutes
          - `1h`: 1 hour

          Defaults to `5m`. See [prompt caching pricing](https://platform.claude.com/docs/en/build-with-claude/prompt-caching?sdk=http) for details.

          - `"5m"`

          - `"1h"`

      - `citations: optional array of BetaTextCitationParam or null`

        - `BetaCitationCharLocationParam object`

          - `type: "char_location"`

          - `cited_text: string`

          - `document_index: number`

            minimum: 0

          - `document_title: string or null`

            minLength: 1, maxLength: 500

          - `end_char_index: number`

          - `start_char_index: number`

            minimum: 0

        - `BetaCitationPageLocationParam object`

          - `type: "page_location"`

          - `cited_text: string`

          - `document_index: number`

            minimum: 0

          - `document_title: string or null`

            minLength: 1, maxLength: 500

          - `end_page_number: number`

          - `start_page_number: number`

            minimum: 1

        - `BetaCitationContentBlockLocationParam object`

          - `type: "content_block_location"`

          - `cited_text: string`

            The full text of the cited block range, concatenated.

            Always equals the contents of `content[start_block_index:end_block_index]` joined together. The text block is the minimal citable unit; this field is never a substring of a single block. Not counted toward output tokens, and not counted toward input tokens when sent back in subsequent turns.

          - `document_index: number`

            minimum: 0

          - `document_title: string or null`

            minLength: 1, maxLength: 500

          - `end_block_index: number`

            Exclusive 0-based end index of the cited block range in the source's `content` array.

            Always greater than `start_block_index`; a single-block citation has `end_block_index = start_block_index + 1`.

          - `start_block_index: number`

            0-based index of the first cited block in the source's `content` array.

            minimum: 0

        - `BetaCitationWebSearchResultLocationParam object`

          - `type: "web_search_result_location"`

          - `cited_text: string`

          - `encrypted_index: string`

          - `title: string or null`

            minLength: 1, maxLength: 512

          - `url: string`

            minLength: 1

        - `BetaCitationSearchResultLocationParam object`

          - `type: "search_result_location"`

          - `cited_text: string`

            The full text of the cited block range, concatenated.

            Always equals the contents of `content[start_block_index:end_block_index]` joined together. The text block is the minimal citable unit; this field is never a substring of a single block. Not counted toward output tokens, and not counted toward input tokens when sent back in subsequent turns.

          - `end_block_index: number`

            Exclusive 0-based end index of the cited block range in the source's `content` array.

            Always greater than `start_block_index`; a single-block citation has `end_block_index = start_block_index + 1`.

          - `search_result_index: number`

            0-based index of the cited search result among all `search_result` content blocks in the request, in the order they appear across messages and tool results.

            Counted separately from `document_index`; server-side web search results are not included in this count.

            minimum: 0

          - `source: string`

          - `start_block_index: number`

            0-based index of the first cited block in the source's `content` array.

            minimum: 0

          - `title: string or null`

    - `BetaImageBlockParam object`

      - `type: "image"`

      - `source: BetaBase64ImageSource or BetaURLImageSource or BetaFileImageSource`

        - `BetaBase64ImageSource object`

          - `type: "base64"`

          - `data: string`

            format: byte

          - `media_type: "image/jpeg" or "image/png" or "image/gif" or "image/webp"`

            - `"image/jpeg"`

            - `"image/png"`

            - `"image/gif"`

            - `"image/webp"`

        - `BetaURLImageSource object`

          - `type: "url"`

          - `url: string`

        - `BetaFileImageSource object`

          - `type: "file"`

          - `file_id: string`

      - `cache_control: optional BetaCacheControlEphemeral or null`

        Create a cache control breakpoint at this content block.

      - `transformations: optional BetaImageTransformationsParam or null`

        Configures the transformations the server applies to this image before the model observes it. Each key names a condition the server transforms images for; its value selects the transformation applied. Omitted keys keep their default behavior, and an empty object is equivalent to omitting the field.

        - `oversized_image: optional "downsize" or "error"`

          What the server does when this image exceeds the model's maximum image size. `"downsize"` (the default) scales the image down to fit, which changes the dimensions the model observes without telling you. `"error"` instead rejects the request with a 400 error naming the image's dimensions and the largest dimensions that fit, so you can scale the image deliberately — your image is never silently scaled down.

          - `"downsize"`

          - `"error"`

    - `BetaRequestDocumentBlock object`

      - `type: "document"`

      - `source: BetaBase64PDFSource or BetaPlainTextSource or BetaContentBlockSource or 2 more`

        - `BetaBase64PDFSource object`

          - `type: "base64"`

          - `data: string`

            format: byte

          - `media_type: "application/pdf"`

        - `BetaPlainTextSource object`

          - `type: "text"`

          - `data: string`

          - `media_type: "text/plain"`

        - `BetaContentBlockSource object`

          - `type: "content"`

          - `content: string or array of BetaContentBlockSourceContent`

            - `string`

            - `BetaContentBlockSourceContent = array of BetaContentBlockSourceContent`

              - `BetaTextBlockParam object`

              - `BetaImageBlockParam object`

        - `BetaURLPDFSource object`

          - `type: "url"`

          - `url: string`

        - `BetaFileDocumentSource object`

          - `type: "file"`

          - `file_id: string`

      - `cache_control: optional BetaCacheControlEphemeral or null`

        Create a cache control breakpoint at this content block.

      - `citations: optional BetaCitationsConfigParam or null`

        - `enabled: optional boolean`

      - `context: optional string or null`

        minLength: 1

      - `title: optional string or null`

        minLength: 1, maxLength: 500

    - `BetaSearchResultBlockParam object`

      - `type: "search_result"`

      - `content: array of BetaTextBlockParam`

        - `type: "text"`

        - `text: string`

          minLength: 1

        - `cache_control: optional BetaCacheControlEphemeral or null`

          Create a cache control breakpoint at this content block.

        - `citations: optional array of BetaTextCitationParam or null`

      - `source: string`

      - `title: string`

      - `cache_control: optional BetaCacheControlEphemeral or null`

        Create a cache control breakpoint at this content block.

      - `citations: optional BetaCitationsConfigParam`

    - `BetaThinkingBlockParam object`

      - `type: "thinking"`

      - `signature: string`

        The `signature` value of this thinking block, exactly as returned by the API in a previous response. Used to verify that the block was generated by Claude.

        Thinking blocks must be passed back unmodified and in their original order; a modified block results in a 400 `invalid_request_error`.

      - `thinking: string`

        The `thinking` text of this block as returned by the API.

    - `BetaRedactedThinkingBlockParam object`

      - `type: "redacted_thinking"`

      - `data: string`

        The `data` value of this redacted thinking block, exactly as returned by the API in a previous response. Opaque and encrypted; pass it back unchanged.

    - `BetaToolUseBlockParam object`

      - `type: "tool_use"`

      - `id: string`

        pattern: ^[a-zA-Z0-9_-]+$

      - `input: map[unknown]`

      - `name: string`

        minLength: 1, maxLength: 200

      - `cache_control: optional BetaCacheControlEphemeral or null`

        Create a cache control breakpoint at this content block.

      - `caller: optional BetaDirectCaller or BetaServerToolCaller or BetaServerToolCaller20260120`

        - `BetaDirectCaller object`

          Tool invocation directly from the model.

          - `type: "direct"`

        - `BetaServerToolCaller object`

          Tool invocation generated by a server-side tool.

          - `type: "code_execution_20250825"`

          - `tool_id: string`

            pattern: ^srvtoolu_[a-zA-Z0-9_]+$

        - `BetaServerToolCaller20260120 object`

          - `type: "code_execution_20260120"`

          - `tool_id: string`

            pattern: ^srvtoolu_[a-zA-Z0-9_]+$

      - `toolset_name: optional string or null`

        For a toolset member tool_use, the toolset family this member belongs to.

        minLength: 1, maxLength: 64, pattern: ^[a-zA-Z0-9_-]+$

    - `BetaToolResultBlockParam object`

      - `type: "tool_result"`

      - `tool_use_id: string`

        pattern: ^[a-zA-Z0-9_-]+$

      - `cache_control: optional BetaCacheControlEphemeral or null`

        Create a cache control breakpoint at this content block.

      - `content: optional string or array of BetaTextBlockParam or BetaImageBlockParam or BetaSearchResultBlockParam or 3 more`

        - `string`

        - `array of BetaTextBlockParam or BetaImageBlockParam or BetaSearchResultBlockParam or 3 more`

          - `BetaTextBlockParam object`

          - `BetaImageBlockParam object`

          - `BetaSearchResultBlockParam object`

          - `BetaRequestDocumentBlock object`

          - `BetaToolReferenceBlockParam object`

            Tool reference block that can be included in tool_result content.

            - `type: "tool_reference"`

            - `tool_name: string`

              minLength: 1, maxLength: 256, pattern: ^[a-zA-Z0-9_-]{1,256}$

            - `cache_control: optional BetaCacheControlEphemeral or null`

              Create a cache control breakpoint at this content block.

          - `BetaBrowserStateBlockParam object`

            The caller's browser state after a browser toolset member call —
            the full inventory of open tabs, which tab is active, and any side
            effects (tabs opened, download state changes) the call produced.

            At most one per `tool_result`, only on a non-error result answering a
            browser toolset member `tool_use`. The server renders the
            model-visible text from it; the model never sees the raw fields.

            - `type: "browser_state"`

            - `tabs: array of BetaBrowserStateTabEntry`

              All tabs open in the browser after this call — the full inventory, not a delta. May be empty. Whenever non-empty, exactly one entry carries `active: true`.

              maxItems: 100

              - `tab_id: string`

                The caller-assigned identifier for this tab, unique within the inventory.

                minLength: 1, maxLength: 4096, pattern: ^[^\x00-\x1f\x7f-\x9f\u2028\u2029]*$

              - `title: string`

                The title of the page the tab is showing. May be empty.

                maxLength: 4096, pattern: ^[^\x00-\x1f\x7f-\x9f\u2028\u2029]*$

              - `url: string`

                The URL of the page the tab is showing. May be empty.

                maxLength: 4096, pattern: ^[^\x00-\x1f\x7f-\x9f\u2028\u2029]*$

              - `active: optional boolean`

                Whether this tab is the active tab after this call. Whenever `tabs` is non-empty, exactly one entry is marked `active: true`.

            - `cache_control: optional BetaCacheControlEphemeral or null`

              Create a cache control breakpoint at this content block.

            - `state_changes: optional array of BetaBrowserStateChange or null`

              Tabs opened and download state changes during this call. "Nothing to report" is expressed by omitting the field, never by an empty list.

              minItems: 1, maxItems: 200

              - `BetaBrowserStateChangeTabOpened object`

                A tab this call's execution opened that remains open at its end —
                the creation delta of the `tabs` inventory, not an event log.

                Carries only the `tab_id`; the tab's `title` and `url` live on its
                `tabs` entry, which must include the same `tab_id`. A tab opened
                during a failed call gets no deferred `tab_opened`; it simply appears
                in the next result's `tabs` inventory.

                - `type: "tab_opened"`

                - `tab_id: string`

                  The `tab_id` of the opened tab, present in `tabs`.

                  minLength: 1, maxLength: 4096, pattern: ^[^\x00-\x1f\x7f-\x9f\u2028\u2029]*$

              - `BetaBrowserStateChangeDownloadStarted object`

                A file download that started during this call.

                - `type: "download_started"`

                - `download_id: string`

                  The caller-assigned identifier for this download, stable across the state changes reporting it.

                  minLength: 1, maxLength: 4096, pattern: ^[^\x00-\x1f\x7f-\x9f\u2028\u2029]*$

                - `url: string`

                  The final post-redirect URL the download was served from.

                  maxLength: 4096, pattern: ^[^\x00-\x1f\x7f-\x9f\u2028\u2029]*$

              - `BetaBrowserStateChangeDownloadCompleted object`

                A file download that finished during this call, reported with the
                same `download_id` as its `download_started` — or without a prior
                `download_started`, when the download finished during the call that
                started it (at most one state change per `download_id` per result).

                - `type: "download_completed"`

                - `download_id: string`

                  The caller-assigned identifier for this download, stable across the state changes reporting it.

                  minLength: 1, maxLength: 4096, pattern: ^[^\x00-\x1f\x7f-\x9f\u2028\u2029]*$

                - `url: string`

                  The final post-redirect URL the download was served from.

                  maxLength: 4096, pattern: ^[^\x00-\x1f\x7f-\x9f\u2028\u2029]*$

                - `path: optional string or null`

                  Where the executor saved the file, on the executor's filesystem. Only included when another tool in the same environment can read the file at that path.

                  maxLength: 4096, pattern: ^[^\x00-\x1f\x7f-\x9f\u2028\u2029]*$

                - `size_bytes: optional number or null`

                  The completed download's size.

                  minimum: 0

              - `BetaBrowserStateChangeDownloadFailed object`

                A file download that failed — or was cancelled — during this call.

                - `type: "download_failed"`

                - `download_id: string`

                  The caller-assigned identifier for this download, stable across the state changes reporting it.

                  minLength: 1, maxLength: 4096, pattern: ^[^\x00-\x1f\x7f-\x9f\u2028\u2029]*$

                - `url: string`

                  The final post-redirect URL the download was served from.

                  maxLength: 4096, pattern: ^[^\x00-\x1f\x7f-\x9f\u2028\u2029]*$

                - `error: optional string or null`

                  The failure or cancellation detail, when known.

                  maxLength: 4096, pattern: ^[^\x00-\x1f\x7f-\x9f\u2028\u2029]*$

      - `is_error: optional boolean`

      - `status: optional "running" or "completed" or "failed"`

        The state of the tool call after this result. `running` keeps the call open, so that later `user` messages can send more results for it. `running` works only for a call to a custom tool that the request defines, and only when the model made that call directly, not from code execution. The request must then declare the `wait_20261101` tool. `completed` and `failed` end the call, and `failed` means the same as `is_error: true`. `status` and `is_error` cannot be sent together. Without `status`, the call ends as `failed` if `is_error` is true, and as `completed` otherwise.

        - `"running"`

        - `"completed"`

        - `"failed"`

      - `toolset_name: optional string or null`

        For a toolset member tool_result, the toolset family of the paired tool_use.

        minLength: 1, maxLength: 64, pattern: ^[a-zA-Z0-9_-]+$

    - `BetaServerToolUseBlockParam object`

      - `type: "server_tool_use"`

      - `id: string`

        pattern: ^srvtoolu_[a-zA-Z0-9_]+$

      - `input: map[unknown]`

      - `name: "advisor" or "web_search" or "web_fetch" or 5 more`

        - `"advisor"`

        - `"web_search"`

        - `"web_fetch"`

        - `"code_execution"`

        - `"bash_code_execution"`

        - `"text_editor_code_execution"`

        - `"tool_search_tool_regex"`

        - `"tool_search_tool_bm25"`

      - `cache_control: optional BetaCacheControlEphemeral or null`

        Create a cache control breakpoint at this content block.

      - `caller: optional BetaDirectCaller or BetaServerToolCaller or BetaServerToolCaller20260120`

        - `BetaDirectCaller object`

          Tool invocation directly from the model.

        - `BetaServerToolCaller object`

          Tool invocation generated by a server-side tool.

        - `BetaServerToolCaller20260120 object`

    - `BetaWebSearchToolResultBlockParam object`

      - `type: "web_search_tool_result"`

      - `content: BetaWebSearchToolResultBlockParamContent`

        - `ResultBlock = array of BetaWebSearchResultBlockParam`

          - `type: "web_search_result"`

          - `encrypted_content: string`

          - `title: string`

          - `url: string`

          - `page_age: optional string or null`

        - `BetaWebSearchToolRequestErrorObject object`

          - `type: "web_search_tool_result_error"`

          - `error_code: BetaWebSearchToolResultErrorCode`

            - `"invalid_tool_input"`

            - `"unavailable"`

            - `"max_uses_exceeded"`

            - `"too_many_requests"`

            - `"query_too_long"`

            - `"request_too_large"`

      - `tool_use_id: string`

        pattern: ^srvtoolu_[a-zA-Z0-9_]+$

      - `cache_control: optional BetaCacheControlEphemeral or null`

        Create a cache control breakpoint at this content block.

      - `caller: optional BetaDirectCaller or BetaServerToolCaller or BetaServerToolCaller20260120`

        - `BetaDirectCaller object`

          Tool invocation directly from the model.

        - `BetaServerToolCaller object`

          Tool invocation generated by a server-side tool.

        - `BetaServerToolCaller20260120 object`

    - `BetaWebFetchToolResultBlockParam object`

      - `type: "web_fetch_tool_result"`

      - `content: BetaWebFetchToolResultErrorBlockParam or BetaWebFetchBlockParam`

        - `BetaWebFetchToolResultErrorBlockParam object`

          - `type: "web_fetch_tool_result_error"`

          - `error_code: BetaWebFetchToolResultErrorCode`

            - `"invalid_tool_input"`

            - `"url_too_long"`

            - `"url_not_allowed"`

            - `"url_not_in_prior_context"`

            - `"url_not_accessible"`

            - `"unsupported_content_type"`

            - `"too_many_requests"`

            - `"max_uses_exceeded"`

            - `"unavailable"`

            - `"content_too_large"`

        - `BetaWebFetchBlockParam object`

          - `type: "web_fetch_result"`

          - `content: BetaRequestDocumentBlock`

          - `url: string`

            Fetched content URL

          - `retrieved_at: optional string or null`

            ISO 8601 timestamp when the content was retrieved

      - `tool_use_id: string`

        pattern: ^srvtoolu_[a-zA-Z0-9_]+$

      - `cache_control: optional BetaCacheControlEphemeral or null`

        Create a cache control breakpoint at this content block.

      - `caller: optional BetaDirectCaller or BetaServerToolCaller or BetaServerToolCaller20260120`

        - `BetaDirectCaller object`

          Tool invocation directly from the model.

        - `BetaServerToolCaller object`

          Tool invocation generated by a server-side tool.

        - `BetaServerToolCaller20260120 object`

    - `BetaAdvisorToolResultBlockParam object`

      - `type: "advisor_tool_result"`

      - `content: BetaAdvisorToolResultErrorParam or BetaAdvisorResultBlockParam or BetaAdvisorRedactedResultBlockParam`

        - `BetaAdvisorToolResultErrorParam object`

          - `type: "advisor_tool_result_error"`

          - `error_code: "max_uses_exceeded" or "prompt_too_long" or "too_many_requests" or 4 more`

            - `"max_uses_exceeded"`

            - `"prompt_too_long"`

            - `"too_many_requests"`

            - `"overloaded"`

            - `"unavailable"`

            - `"execution_time_exceeded"`

            - `"model_not_found"`

        - `BetaAdvisorResultBlockParam object`

          - `type: "advisor_result"`

          - `text: string`

          - `stop_reason: optional string or null`

        - `BetaAdvisorRedactedResultBlockParam object`

          - `type: "advisor_redacted_result"`

          - `encrypted_content: string`

            Opaque blob produced by a prior response; must be round-tripped verbatim.

          - `stop_reason: optional string or null`

      - `tool_use_id: string`

        pattern: ^srvtoolu_[a-zA-Z0-9_]+$

      - `cache_control: optional BetaCacheControlEphemeral or null`

        Create a cache control breakpoint at this content block.

    - `BetaCodeExecutionToolResultBlockParam object`

      - `type: "code_execution_tool_result"`

      - `content: BetaCodeExecutionToolResultBlockParamContent`

        - `BetaCodeExecutionToolResultErrorParam object`

          - `type: "code_execution_tool_result_error"`

          - `error_code: BetaCodeExecutionToolResultErrorCode`

            - `"invalid_tool_input"`

            - `"unavailable"`

            - `"too_many_requests"`

            - `"execution_time_exceeded"`

        - `BetaCodeExecutionResultBlockParam object`

          - `type: "code_execution_result"`

          - `content: array of BetaCodeExecutionOutputBlockParam`

            - `type: "code_execution_output"`

            - `file_id: string`

          - `return_code: number`

          - `stderr: string`

          - `stdout: string`

        - `BetaEncryptedCodeExecutionResultBlockParam object`

          The output and exit code of Python code that Claude ran with the code execution tool, with standard output in encrypted form, sent back in a later request.

          - `type: "encrypted_code_execution_result"`

          - `content: array of BetaCodeExecutionOutputBlockParam`

            - `type: "code_execution_output"`

            - `file_id: string`

          - `encrypted_stdout: string`

          - `return_code: number`

          - `stderr: string`

      - `tool_use_id: string`

        pattern: ^srvtoolu_[a-zA-Z0-9_]+$

      - `cache_control: optional BetaCacheControlEphemeral or null`

        Create a cache control breakpoint at this content block.

    - `BetaBashCodeExecutionToolResultBlockParam object`

      - `type: "bash_code_execution_tool_result"`

      - `content: BetaBashCodeExecutionToolResultErrorParam or BetaBashCodeExecutionResultBlockParam`

        - `BetaBashCodeExecutionToolResultErrorParam object`

          - `type: "bash_code_execution_tool_result_error"`

          - `error_code: "invalid_tool_input" or "unavailable" or "too_many_requests" or 2 more`

            - `"invalid_tool_input"`

            - `"unavailable"`

            - `"too_many_requests"`

            - `"execution_time_exceeded"`

            - `"output_file_too_large"`

        - `BetaBashCodeExecutionResultBlockParam object`

          - `type: "bash_code_execution_result"`

          - `content: array of BetaBashCodeExecutionOutputBlockParam`

            - `type: "bash_code_execution_output"`

            - `file_id: string`

          - `return_code: number`

          - `stderr: string`

          - `stdout: string`

      - `tool_use_id: string`

        pattern: ^srvtoolu_[a-zA-Z0-9_]+$

      - `cache_control: optional BetaCacheControlEphemeral or null`

        Create a cache control breakpoint at this content block.

    - `BetaTextEditorCodeExecutionToolResultBlockParam object`

      - `type: "text_editor_code_execution_tool_result"`

      - `content: BetaTextEditorCodeExecutionToolResultErrorParam or BetaTextEditorCodeExecutionViewResultBlockParam or BetaTextEditorCodeExecutionCreateResultBlockParam or BetaTextEditorCodeExecutionStrReplaceResultBlockParam`

        - `BetaTextEditorCodeExecutionToolResultErrorParam object`

          - `type: "text_editor_code_execution_tool_result_error"`

          - `error_code: "invalid_tool_input" or "unavailable" or "too_many_requests" or 2 more`

            - `"invalid_tool_input"`

            - `"unavailable"`

            - `"too_many_requests"`

            - `"execution_time_exceeded"`

            - `"file_not_found"`

          - `error_message: optional string or null`

        - `BetaTextEditorCodeExecutionViewResultBlockParam object`

          - `type: "text_editor_code_execution_view_result"`

          - `content: string`

          - `file_type: "text" or "image" or "pdf"`

            - `"text"`

            - `"image"`

            - `"pdf"`

          - `num_lines: optional number or null`

          - `start_line: optional number or null`

          - `total_lines: optional number or null`

        - `BetaTextEditorCodeExecutionCreateResultBlockParam object`

          - `type: "text_editor_code_execution_create_result"`

          - `is_file_update: boolean`

        - `BetaTextEditorCodeExecutionStrReplaceResultBlockParam object`

          - `type: "text_editor_code_execution_str_replace_result"`

          - `lines: optional array of string or null`

          - `new_lines: optional number or null`

          - `new_start: optional number or null`

          - `old_lines: optional number or null`

          - `old_start: optional number or null`

      - `tool_use_id: string`

        pattern: ^srvtoolu_[a-zA-Z0-9_]+$

      - `cache_control: optional BetaCacheControlEphemeral or null`

        Create a cache control breakpoint at this content block.

    - `BetaToolSearchToolResultBlockParam object`

      - `type: "tool_search_tool_result"`

      - `content: BetaToolSearchToolResultErrorParam or BetaToolSearchToolSearchResultBlockParam`

        - `BetaToolSearchToolResultErrorParam object`

          - `type: "tool_search_tool_result_error"`

          - `error_code: "invalid_tool_input" or "unavailable" or "too_many_requests" or "execution_time_exceeded"`

            - `"invalid_tool_input"`

            - `"unavailable"`

            - `"too_many_requests"`

            - `"execution_time_exceeded"`

          - `error_message: optional string or null`

        - `BetaToolSearchToolSearchResultBlockParam object`

          - `type: "tool_search_tool_search_result"`

          - `tool_references: array of BetaToolReferenceBlockParam`

            - `type: "tool_reference"`

            - `tool_name: string`

              minLength: 1, maxLength: 256, pattern: ^[a-zA-Z0-9_-]{1,256}$

            - `cache_control: optional BetaCacheControlEphemeral or null`

              Create a cache control breakpoint at this content block.

      - `tool_use_id: string`

        pattern: ^srvtoolu_[a-zA-Z0-9_]+$

      - `cache_control: optional BetaCacheControlEphemeral or null`

        Create a cache control breakpoint at this content block.

    - `BetaMCPToolUseBlockParam object`

      - `type: "mcp_tool_use"`

      - `id: string`

        pattern: ^[a-zA-Z0-9_-]+$

      - `input: map[unknown]`

      - `name: string`

      - `server_name: string`

        The name of the MCP server

      - `cache_control: optional BetaCacheControlEphemeral or null`

        Create a cache control breakpoint at this content block.

    - `BetaRequestMCPToolResultBlockParam object`

      - `type: "mcp_tool_result"`

      - `tool_use_id: string`

        pattern: ^[a-zA-Z0-9_-]+$

      - `cache_control: optional BetaCacheControlEphemeral or null`

        Create a cache control breakpoint at this content block.

      - `content: optional string or array of BetaMCPToolResultContentParam`

        - `string`

        - `BetaMCPToolResultBlockParamContent = array of BetaMCPToolResultContentParam`

          - `BetaTextBlockParam object`

          - `BetaMCPToolResultImageBlockParam object`

            An image from an MCP tool's result, sent back from an earlier response.

            - `type: "image"`

            - `source: BetaBase64ImageSource`

              The image's media type and base64 data.

              - `BetaBase64ImageSource object`

            - `transformations: optional BetaImageTransformationsParam or null`

              Configures the transformations the server applies to this image before the model observes it.

      - `is_error: optional boolean`

    - `BetaContainerUploadBlockParam object`

      A content block that represents a file to be uploaded to the container
      Files uploaded via this block will be available in the container's input directory.

      - `type: "container_upload"`

      - `file_id: string`

      - `cache_control: optional BetaCacheControlEphemeral or null`

        Create a cache control breakpoint at this content block.

    - `BetaCompactionBlockParam object`

      A compaction block containing summary of previous context.

      Users should round-trip these blocks from responses to subsequent requests
      to maintain context across compaction boundaries.

      When content is None, the block represents a failed compaction. The server
      treats these as no-ops. Empty string content is not allowed.

      - `type: "compaction"`

      - `cache_control: optional BetaCacheControlEphemeral or null`

        Create a cache control breakpoint at this content block.

      - `content: optional string or null`

        Summary of previously compacted content, or null if compaction failed

      - `encrypted_content: optional string or null`

        Opaque metadata from prior compaction, to be round-tripped verbatim

      - `signature: optional string or null`

        The block's signature as returned, to be sent back verbatim

      - `tool_changes: optional array of BetaRequestToolAdditionBlock or BetaRequestToolRemovalBlock or null`

        The tool changes of the compacted range, as the server returned them on this block: the `tool_addition` and `tool_removal` entries that take the request's `tools` to the tool set in effect at the end of the range. Send them back unchanged with the block.

        - `BetaRequestToolAdditionBlock object`

          Mid-conversation directive to make a tool available.

          `tool` is a reference to a tool (or MCP toolset) declared in the
          request's `tools`. Under the `inline-tools-2026-09-15` beta it may
          instead be a reference to a tool defined earlier in `messages`, or a
          `tool_definition` object that carries an inline tool definition in
          `definition` (the same object a `tools` entry holds). An `mcp_toolset`
          definition also requires `mcp-client-2026-09-15` or a later MCP beta. The tool is
          offered to the model from this point in the conversation onward.

          - `type: "tool_addition"`

          - `tool: BetaToolChangeToolReference or BetaToolChangeMCPToolReference or BetaToolChangeMCPToolsetReference or BetaToolChangeToolDefinitionParam`

            - `BetaToolChangeToolReference object`

              Reference to a single tool, by the name the model uses to call it: a
              tool declared in `tools` or defined by an earlier `tool_addition`
              block. Does not accept the composed `{server}_{name}` form the server
              assigns to MCP-resolved tools; use `mcp_tool_reference` or
              `mcp_toolset_reference` for those.

              - `type: "tool_reference"`

              - `name: string`

                pattern: ^[a-zA-Z0-9_-]{1,128}$

            - `BetaToolChangeMCPToolReference object`

              Reference to a single MCP tool by its server and remote name; the
              same `server_name`/`name` pair `mcp_tool_use` carries.

              - `type: "mcp_tool_reference"`

              - `name: string`

              - `server_name: string`

            - `BetaToolChangeMCPToolsetReference object`

              Reference to every tool in the named MCP server's toolset.

              - `type: "mcp_toolset_reference"`

              - `server_name: string`

            - `BetaToolChangeToolDefinitionParam object`

              A tool defined by value: `definition` is a `tools` entry (any kind
              `tools` accepts, an MCP toolset included). An `mcp_toolset` given here
              also requires `mcp-client-2026-09-15` or a later MCP beta.

              - `type: "tool_definition"`

              - `definition: BetaToolUnion`

                - `BetaTool object`

                  - `type: optional "custom" or null`

                  - `input_schema: object`

                    [JSON schema](https://json-schema.org/draft/2020-12) for this tool's input.

                    This defines the shape of the `input` that your tool accepts and that the model will produce.

                    - `type: "object"`

                    - `properties: optional map[unknown] or null`

                    - `required: optional array of string or null`

                  - `name: string`

                    Name of the tool.

                    This is how the tool will be called by the model and in `tool_use` blocks.

                    minLength: 1, maxLength: 128, pattern: ^[a-zA-Z0-9_-]{1,128}$

                  - `allowed_callers: optional array of "direct" or "code_execution_20250825" or "code_execution_20260120" or "code_execution_20260521"`

                    - `"direct"`

                    - `"code_execution_20250825"`

                    - `"code_execution_20260120"`

                    - `"code_execution_20260521"`

                  - `cache_control: optional BetaCacheControlEphemeral or null`

                    Create a cache control breakpoint at this content block.

                  - `defer_loading: optional boolean`

                    If true, tool will not be included in initial system prompt. Only loaded when returned via tool_reference from tool search.

                  - `description: optional string`

                    Description of what this tool does.

                    Tool descriptions should be as detailed as possible. The more information that the model has about what the tool is and how to use it, the better it will perform. You can use natural language descriptions to reinforce important aspects of the tool input JSON schema.

                  - `eager_input_streaming: optional boolean or null`

                    Enable eager input streaming for this tool. When true, tool input parameters will be streamed incrementally as they are generated, and types will be inferred on-the-fly rather than buffering the full JSON output. When false, streaming is disabled for this tool even if the fine-grained-tool-streaming beta is active. When null (default), uses the default behavior based on beta headers.

                  - `input_examples: optional array of map[unknown]`

                  - `strict: optional boolean`

                    When true, guarantees schema validation on tool names and inputs

                - `BetaToolBash20241022 object`

                  - `type: "bash_20241022"`

                  - `name: "bash"`

                    Name of the tool.

                    This is how the tool will be called by the model and in `tool_use` blocks.

                  - `allowed_callers: optional array of "direct" or "code_execution_20250825" or "code_execution_20260120" or "code_execution_20260521"`

                    - `"direct"`

                    - `"code_execution_20250825"`

                    - `"code_execution_20260120"`

                    - `"code_execution_20260521"`

                  - `cache_control: optional BetaCacheControlEphemeral or null`

                    Create a cache control breakpoint at this content block.

                  - `defer_loading: optional boolean`

                    If true, tool will not be included in initial system prompt. Only loaded when returned via tool_reference from tool search.

                  - `input_examples: optional array of map[unknown]`

                  - `strict: optional boolean`

                    When true, guarantees schema validation on tool names and inputs

                - `BetaToolBash20250124 object`

                  - `type: "bash_20250124"`

                  - `name: "bash"`

                    Name of the tool.

                    This is how the tool will be called by the model and in `tool_use` blocks.

                  - `allowed_callers: optional array of "direct" or "code_execution_20250825" or "code_execution_20260120" or "code_execution_20260521"`

                    - `"direct"`

                    - `"code_execution_20250825"`

                    - `"code_execution_20260120"`

                    - `"code_execution_20260521"`

                  - `cache_control: optional BetaCacheControlEphemeral or null`

                    Create a cache control breakpoint at this content block.

                  - `defer_loading: optional boolean`

                    If true, tool will not be included in initial system prompt. Only loaded when returned via tool_reference from tool search.

                  - `input_examples: optional array of map[unknown]`

                  - `strict: optional boolean`

                    When true, guarantees schema validation on tool names and inputs

                - `BetaCodeExecutionTool20250522 object`

                  - `type: "code_execution_20250522"`

                  - `name: "code_execution"`

                    Name of the tool.

                    This is how the tool will be called by the model and in `tool_use` blocks.

                  - `allowed_callers: optional array of "direct" or "code_execution_20250825" or "code_execution_20260120" or "code_execution_20260521"`

                    - `"direct"`

                    - `"code_execution_20250825"`

                    - `"code_execution_20260120"`

                    - `"code_execution_20260521"`

                  - `cache_control: optional BetaCacheControlEphemeral or null`

                    Create a cache control breakpoint at this content block.

                  - `defer_loading: optional boolean`

                    If true, tool will not be included in initial system prompt. Only loaded when returned via tool_reference from tool search.

                  - `strict: optional boolean`

                    When true, guarantees schema validation on tool names and inputs

                - `BetaCodeExecutionTool20250825 object`

                  - `type: "code_execution_20250825"`

                  - `name: "code_execution"`

                    Name of the tool.

                    This is how the tool will be called by the model and in `tool_use` blocks.

                  - `allowed_callers: optional array of "direct" or "code_execution_20250825" or "code_execution_20260120" or "code_execution_20260521"`

                    - `"direct"`

                    - `"code_execution_20250825"`

                    - `"code_execution_20260120"`

                    - `"code_execution_20260521"`

                  - `cache_control: optional BetaCacheControlEphemeral or null`

                    Create a cache control breakpoint at this content block.

                  - `defer_loading: optional boolean`

                    If true, tool will not be included in initial system prompt. Only loaded when returned via tool_reference from tool search.

                  - `strict: optional boolean`

                    When true, guarantees schema validation on tool names and inputs

                - `BetaCodeExecutionTool20260120 object`

                  A `tools` entry for the code execution tool, version `code_execution_20260120`. It adds REPL state persistence to version `code_execution_20250825`.

                  REPL state persistence applies with programmatic tool calling. With it, the Python interpreter state, such as variable bindings, persists across requests that reuse the container.

                  See the [code execution tool guide](https://platform.claude.com/docs/en/agents-and-tools/tool-use/code-execution-tool?sdk=http#tool-versions) to learn what each tool version adds.

                  - `type: "code_execution_20260120"`

                  - `name: "code_execution"`

                    Name of the tool.

                    This is how the tool will be called by the model and in `tool_use` blocks.

                  - `allowed_callers: optional array of "direct" or "code_execution_20250825" or "code_execution_20260120" or "code_execution_20260521"`

                    - `"direct"`

                    - `"code_execution_20250825"`

                    - `"code_execution_20260120"`

                    - `"code_execution_20260521"`

                  - `cache_control: optional BetaCacheControlEphemeral or null`

                    Create a cache control breakpoint at this content block.

                  - `defer_loading: optional boolean`

                    If true, tool will not be included in initial system prompt. Only loaded when returned via tool_reference from tool search.

                  - `strict: optional boolean`

                    When true, guarantees schema validation on tool names and inputs

                - `BetaCodeExecutionTool20260521 object`

                  Code execution tool with REPL state persistence.

                  - `type: "code_execution_20260521"`

                  - `name: "code_execution"`

                    Name of the tool.

                    This is how the tool will be called by the model and in `tool_use` blocks.

                  - `allowed_callers: optional array of "direct" or "code_execution_20250825" or "code_execution_20260120" or "code_execution_20260521"`

                    - `"direct"`

                    - `"code_execution_20250825"`

                    - `"code_execution_20260120"`

                    - `"code_execution_20260521"`

                  - `cache_control: optional BetaCacheControlEphemeral or null`

                    Create a cache control breakpoint at this content block.

                  - `defer_loading: optional boolean`

                    If true, tool will not be included in initial system prompt. Only loaded when returned via tool_reference from tool search.

                  - `strict: optional boolean`

                    When true, guarantees schema validation on tool names and inputs

                - `BetaBrowserToolset20260801 object`

                  The browser toolset: a single `tools[]` entry (carrying no
                  `name`) that declares the browser tool family. The model is served
                  the family's tool with any members disabled via `configs` removed
                  from its schema.

                  - `type: "browser_toolset_20260801"`

                  - `cache_control: optional BetaCacheControlEphemeral or null`

                    Create a cache control breakpoint at this content block.

                  - `configs: optional BetaBrowserToolsetConfigs or null`

                    Sparse per-member overrides, keyed by member name. Absent, null, and {} are equivalent; a member's defaults apply wherever its key is absent.

                    - `type: optional BetaBrowserTypeConfig or null`

                      `type`'s config overrides.

                      - `defer_loading: optional boolean or null`

                        Defer loading for this member. Must resolve to the same value on every enabled member of the toolset.

                      - `enabled: optional boolean or null`

                        Whether this member is offered to the model. Default is per member, per the toolset's documentation. A member whose enabled resolves false is withheld from the served schema.

                    - `close_tab: optional BetaBrowserCloseTabConfig or null`

                      `close_tab`'s config overrides.

                      - `defer_loading: optional boolean or null`

                        Defer loading for this member. Must resolve to the same value on every enabled member of the toolset.

                      - `enabled: optional boolean or null`

                        Whether this member is offered to the model. Default is per member, per the toolset's documentation. A member whose enabled resolves false is withheld from the served schema.

                    - `double_click: optional BetaBrowserDoubleClickConfig or null`

                      `double_click`'s config overrides.

                      - `defer_loading: optional boolean or null`

                        Defer loading for this member. Must resolve to the same value on every enabled member of the toolset.

                      - `enabled: optional boolean or null`

                        Whether this member is offered to the model. Default is per member, per the toolset's documentation. A member whose enabled resolves false is withheld from the served schema.

                    - `file_upload: optional BetaBrowserFileUploadConfig or null`

                      `file_upload`'s config overrides.

                      - `defer_loading: optional boolean or null`

                        Defer loading for this member. Must resolve to the same value on every enabled member of the toolset.

                      - `enabled: optional boolean or null`

                        Whether this member is offered to the model. Default is per member, per the toolset's documentation. A member whose enabled resolves false is withheld from the served schema.

                    - `find: optional BetaBrowserFindConfig or null`

                      `find`'s config overrides.

                      - `defer_loading: optional boolean or null`

                        Defer loading for this member. Must resolve to the same value on every enabled member of the toolset.

                      - `enabled: optional boolean or null`

                        Whether this member is offered to the model. Default is per member, per the toolset's documentation. A member whose enabled resolves false is withheld from the served schema.

                    - `form_input: optional BetaBrowserFormInputConfig or null`

                      `form_input`'s config overrides.

                      - `defer_loading: optional boolean or null`

                        Defer loading for this member. Must resolve to the same value on every enabled member of the toolset.

                      - `enabled: optional boolean or null`

                        Whether this member is offered to the model. Default is per member, per the toolset's documentation. A member whose enabled resolves false is withheld from the served schema.

                    - `get_page_text: optional BetaBrowserGetPageTextConfig or null`

                      `get_page_text`'s config overrides.

                      - `defer_loading: optional boolean or null`

                        Defer loading for this member. Must resolve to the same value on every enabled member of the toolset.

                      - `enabled: optional boolean or null`

                        Whether this member is offered to the model. Default is per member, per the toolset's documentation. A member whose enabled resolves false is withheld from the served schema.

                    - `hold_key: optional BetaBrowserHoldKeyConfig or null`

                      `hold_key`'s config overrides.

                      - `defer_loading: optional boolean or null`

                        Defer loading for this member. Must resolve to the same value on every enabled member of the toolset.

                      - `enabled: optional boolean or null`

                        Whether this member is offered to the model. Default is per member, per the toolset's documentation. A member whose enabled resolves false is withheld from the served schema.

                    - `hover: optional BetaBrowserHoverConfig or null`

                      `hover`'s config overrides.

                      - `defer_loading: optional boolean or null`

                        Defer loading for this member. Must resolve to the same value on every enabled member of the toolset.

                      - `enabled: optional boolean or null`

                        Whether this member is offered to the model. Default is per member, per the toolset's documentation. A member whose enabled resolves false is withheld from the served schema.

                    - `javascript_exec: optional BetaBrowserJavaScriptExecConfig or null`

                      `javascript_exec`'s config overrides.

                      - `defer_loading: optional boolean or null`

                        Defer loading for this member. Must resolve to the same value on every enabled member of the toolset.

                      - `enabled: optional boolean or null`

                        Whether this member is offered to the model. Default is per member, per the toolset's documentation. A member whose enabled resolves false is withheld from the served schema.

                    - `key: optional BetaBrowserKeyConfig or null`

                      `key`'s config overrides.

                      - `defer_loading: optional boolean or null`

                        Defer loading for this member. Must resolve to the same value on every enabled member of the toolset.

                      - `enabled: optional boolean or null`

                        Whether this member is offered to the model. Default is per member, per the toolset's documentation. A member whose enabled resolves false is withheld from the served schema.

                    - `left_click: optional BetaBrowserLeftClickConfig or null`

                      `left_click`'s config overrides.

                      - `defer_loading: optional boolean or null`

                        Defer loading for this member. Must resolve to the same value on every enabled member of the toolset.

                      - `enabled: optional boolean or null`

                        Whether this member is offered to the model. Default is per member, per the toolset's documentation. A member whose enabled resolves false is withheld from the served schema.

                    - `left_click_drag: optional BetaBrowserLeftClickDragConfig or null`

                      `left_click_drag`'s config overrides.

                      - `defer_loading: optional boolean or null`

                        Defer loading for this member. Must resolve to the same value on every enabled member of the toolset.

                      - `enabled: optional boolean or null`

                        Whether this member is offered to the model. Default is per member, per the toolset's documentation. A member whose enabled resolves false is withheld from the served schema.

                    - `left_mouse_down: optional BetaBrowserLeftMouseDownConfig or null`

                      `left_mouse_down`'s config overrides.

                      - `defer_loading: optional boolean or null`

                        Defer loading for this member. Must resolve to the same value on every enabled member of the toolset.

                      - `enabled: optional boolean or null`

                        Whether this member is offered to the model. Default is per member, per the toolset's documentation. A member whose enabled resolves false is withheld from the served schema.

                    - `left_mouse_up: optional BetaBrowserLeftMouseUpConfig or null`

                      `left_mouse_up`'s config overrides.

                      - `defer_loading: optional boolean or null`

                        Defer loading for this member. Must resolve to the same value on every enabled member of the toolset.

                      - `enabled: optional boolean or null`

                        Whether this member is offered to the model. Default is per member, per the toolset's documentation. A member whose enabled resolves false is withheld from the served schema.

                    - `list_tabs: optional BetaBrowserListTabsConfig or null`

                      `list_tabs`'s config overrides.

                      - `defer_loading: optional boolean or null`

                        Defer loading for this member. Must resolve to the same value on every enabled member of the toolset.

                      - `enabled: optional boolean or null`

                        Whether this member is offered to the model. Default is per member, per the toolset's documentation. A member whose enabled resolves false is withheld from the served schema.

                    - `middle_click: optional BetaBrowserMiddleClickConfig or null`

                      `middle_click`'s config overrides.

                      - `defer_loading: optional boolean or null`

                        Defer loading for this member. Must resolve to the same value on every enabled member of the toolset.

                      - `enabled: optional boolean or null`

                        Whether this member is offered to the model. Default is per member, per the toolset's documentation. A member whose enabled resolves false is withheld from the served schema.

                    - `mouse_move: optional BetaBrowserMouseMoveConfig or null`

                      `mouse_move`'s config overrides.

                      - `defer_loading: optional boolean or null`

                        Defer loading for this member. Must resolve to the same value on every enabled member of the toolset.

                      - `enabled: optional boolean or null`

                        Whether this member is offered to the model. Default is per member, per the toolset's documentation. A member whose enabled resolves false is withheld from the served schema.

                    - `navigate: optional BetaBrowserNavigateConfig or null`

                      `navigate`'s config overrides.

                      - `defer_loading: optional boolean or null`

                        Defer loading for this member. Must resolve to the same value on every enabled member of the toolset.

                      - `enabled: optional boolean or null`

                        Whether this member is offered to the model. Default is per member, per the toolset's documentation. A member whose enabled resolves false is withheld from the served schema.

                    - `new_tab: optional BetaBrowserNewTabConfig or null`

                      `new_tab`'s config overrides.

                      - `defer_loading: optional boolean or null`

                        Defer loading for this member. Must resolve to the same value on every enabled member of the toolset.

                      - `enabled: optional boolean or null`

                        Whether this member is offered to the model. Default is per member, per the toolset's documentation. A member whose enabled resolves false is withheld from the served schema.

                    - `read_console: optional BetaBrowserReadConsoleConfig or null`

                      `read_console`'s config overrides.

                      - `defer_loading: optional boolean or null`

                        Defer loading for this member. Must resolve to the same value on every enabled member of the toolset.

                      - `enabled: optional boolean or null`

                        Whether this member is offered to the model. Default is per member, per the toolset's documentation. A member whose enabled resolves false is withheld from the served schema.

                    - `read_network: optional BetaBrowserReadNetworkConfig or null`

                      `read_network`'s config overrides.

                      - `defer_loading: optional boolean or null`

                        Defer loading for this member. Must resolve to the same value on every enabled member of the toolset.

                      - `enabled: optional boolean or null`

                        Whether this member is offered to the model. Default is per member, per the toolset's documentation. A member whose enabled resolves false is withheld from the served schema.

                    - `read_page: optional BetaBrowserReadPageConfig or null`

                      `read_page`'s config overrides.

                      - `defer_loading: optional boolean or null`

                        Defer loading for this member. Must resolve to the same value on every enabled member of the toolset.

                      - `enabled: optional boolean or null`

                        Whether this member is offered to the model. Default is per member, per the toolset's documentation. A member whose enabled resolves false is withheld from the served schema.

                    - `right_click: optional BetaBrowserRightClickConfig or null`

                      `right_click`'s config overrides.

                      - `defer_loading: optional boolean or null`

                        Defer loading for this member. Must resolve to the same value on every enabled member of the toolset.

                      - `enabled: optional boolean or null`

                        Whether this member is offered to the model. Default is per member, per the toolset's documentation. A member whose enabled resolves false is withheld from the served schema.

                    - `screenshot: optional BetaBrowserScreenshotConfig or null`

                      `screenshot`'s config overrides.

                      - `defer_loading: optional boolean or null`

                        Defer loading for this member. Must resolve to the same value on every enabled member of the toolset.

                      - `enabled: optional boolean or null`

                        Whether this member is offered to the model. Default is per member, per the toolset's documentation. A member whose enabled resolves false is withheld from the served schema.

                    - `scroll: optional BetaBrowserScrollConfig or null`

                      `scroll`'s config overrides.

                      - `defer_loading: optional boolean or null`

                        Defer loading for this member. Must resolve to the same value on every enabled member of the toolset.

                      - `enabled: optional boolean or null`

                        Whether this member is offered to the model. Default is per member, per the toolset's documentation. A member whose enabled resolves false is withheld from the served schema.

                    - `scroll_to: optional BetaBrowserScrollToConfig or null`

                      `scroll_to`'s config overrides.

                      - `defer_loading: optional boolean or null`

                        Defer loading for this member. Must resolve to the same value on every enabled member of the toolset.

                      - `enabled: optional boolean or null`

                        Whether this member is offered to the model. Default is per member, per the toolset's documentation. A member whose enabled resolves false is withheld from the served schema.

                    - `switch_tab: optional BetaBrowserSwitchTabConfig or null`

                      `switch_tab`'s config overrides.

                      - `defer_loading: optional boolean or null`

                        Defer loading for this member. Must resolve to the same value on every enabled member of the toolset.

                      - `enabled: optional boolean or null`

                        Whether this member is offered to the model. Default is per member, per the toolset's documentation. A member whose enabled resolves false is withheld from the served schema.

                    - `triple_click: optional BetaBrowserTripleClickConfig or null`

                      `triple_click`'s config overrides.

                      - `defer_loading: optional boolean or null`

                        Defer loading for this member. Must resolve to the same value on every enabled member of the toolset.

                      - `enabled: optional boolean or null`

                        Whether this member is offered to the model. Default is per member, per the toolset's documentation. A member whose enabled resolves false is withheld from the served schema.

                    - `wait: optional BetaBrowserWaitConfig or null`

                      `wait`'s config overrides.

                      - `defer_loading: optional boolean or null`

                        Defer loading for this member. Must resolve to the same value on every enabled member of the toolset.

                      - `enabled: optional boolean or null`

                        Whether this member is offered to the model. Default is per member, per the toolset's documentation. A member whose enabled resolves false is withheld from the served schema.

                    - `zoom: optional BetaBrowserZoomConfig or null`

                      `zoom`'s config overrides.

                      - `defer_loading: optional boolean or null`

                        Defer loading for this member. Must resolve to the same value on every enabled member of the toolset.

                      - `enabled: optional boolean or null`

                        Whether this member is offered to the model. Default is per member, per the toolset's documentation. A member whose enabled resolves false is withheld from the served schema.

                - `BetaToolComputerUse20241022 object`

                  - `type: "computer_20241022"`

                  - `display_height_px: number`

                    The height of the display in pixels.

                    minimum: 1

                  - `display_width_px: number`

                    The width of the display in pixels.

                    minimum: 1

                  - `name: "computer"`

                    Name of the tool.

                    This is how the tool will be called by the model and in `tool_use` blocks.

                  - `allowed_callers: optional array of "direct" or "code_execution_20250825" or "code_execution_20260120" or "code_execution_20260521"`

                    - `"direct"`

                    - `"code_execution_20250825"`

                    - `"code_execution_20260120"`

                    - `"code_execution_20260521"`

                  - `cache_control: optional BetaCacheControlEphemeral or null`

                    Create a cache control breakpoint at this content block.

                  - `defer_loading: optional boolean`

                    If true, tool will not be included in initial system prompt. Only loaded when returned via tool_reference from tool search.

                  - `display_number: optional number or null`

                    The X11 display number (e.g. 0, 1) for the display.

                    minimum: 0

                  - `input_examples: optional array of map[unknown]`

                  - `strict: optional boolean`

                    When true, guarantees schema validation on tool names and inputs

                - `BetaMemoryTool20250818 object`

                  - `type: "memory_20250818"`

                  - `name: "memory"`

                    Name of the tool.

                    This is how the tool will be called by the model and in `tool_use` blocks.

                  - `allowed_callers: optional array of "direct" or "code_execution_20250825" or "code_execution_20260120" or "code_execution_20260521"`

                    - `"direct"`

                    - `"code_execution_20250825"`

                    - `"code_execution_20260120"`

                    - `"code_execution_20260521"`

                  - `cache_control: optional BetaCacheControlEphemeral or null`

                    Create a cache control breakpoint at this content block.

                  - `defer_loading: optional boolean`

                    If true, tool will not be included in initial system prompt. Only loaded when returned via tool_reference from tool search.

                  - `input_examples: optional array of map[unknown]`

                  - `strict: optional boolean`

                    When true, guarantees schema validation on tool names and inputs

                - `BetaToolComputerUse20250124 object`

                  - `type: "computer_20250124"`

                  - `display_height_px: number`

                    The height of the display in pixels.

                    minimum: 1

                  - `display_width_px: number`

                    The width of the display in pixels.

                    minimum: 1

                  - `name: "computer"`

                    Name of the tool.

                    This is how the tool will be called by the model and in `tool_use` blocks.

                  - `allowed_callers: optional array of "direct" or "code_execution_20250825" or "code_execution_20260120" or "code_execution_20260521"`

                    - `"direct"`

                    - `"code_execution_20250825"`

                    - `"code_execution_20260120"`

                    - `"code_execution_20260521"`

                  - `cache_control: optional BetaCacheControlEphemeral or null`

                    Create a cache control breakpoint at this content block.

                  - `defer_loading: optional boolean`

                    If true, tool will not be included in initial system prompt. Only loaded when returned via tool_reference from tool search.

                  - `display_number: optional number or null`

                    The X11 display number (e.g. 0, 1) for the display.

                    minimum: 0

                  - `input_examples: optional array of map[unknown]`

                  - `strict: optional boolean`

                    When true, guarantees schema validation on tool names and inputs

                - `BetaToolTextEditor20241022 object`

                  - `type: "text_editor_20241022"`

                  - `name: "str_replace_editor"`

                    Name of the tool.

                    This is how the tool will be called by the model and in `tool_use` blocks.

                  - `allowed_callers: optional array of "direct" or "code_execution_20250825" or "code_execution_20260120" or "code_execution_20260521"`

                    - `"direct"`

                    - `"code_execution_20250825"`

                    - `"code_execution_20260120"`

                    - `"code_execution_20260521"`

                  - `cache_control: optional BetaCacheControlEphemeral or null`

                    Create a cache control breakpoint at this content block.

                  - `defer_loading: optional boolean`

                    If true, tool will not be included in initial system prompt. Only loaded when returned via tool_reference from tool search.

                  - `input_examples: optional array of map[unknown]`

                  - `strict: optional boolean`

                    When true, guarantees schema validation on tool names and inputs

                - `BetaToolComputerUse20251124 object`

                  - `type: "computer_20251124"`

                  - `display_height_px: number`

                    The height of the display in pixels.

                    minimum: 1

                  - `display_width_px: number`

                    The width of the display in pixels.

                    minimum: 1

                  - `name: "computer"`

                    Name of the tool.

                    This is how the tool will be called by the model and in `tool_use` blocks.

                  - `allowed_callers: optional array of "direct" or "code_execution_20250825" or "code_execution_20260120" or "code_execution_20260521"`

                    - `"direct"`

                    - `"code_execution_20250825"`

                    - `"code_execution_20260120"`

                    - `"code_execution_20260521"`

                  - `cache_control: optional BetaCacheControlEphemeral or null`

                    Create a cache control breakpoint at this content block.

                  - `defer_loading: optional boolean`

                    If true, tool will not be included in initial system prompt. Only loaded when returned via tool_reference from tool search.

                  - `display_number: optional number or null`

                    The X11 display number (e.g. 0, 1) for the display.

                    minimum: 0

                  - `enable_zoom: optional boolean`

                    Whether to enable an action to take a zoomed-in screenshot of the screen.

                  - `input_examples: optional array of map[unknown]`

                  - `strict: optional boolean`

                    When true, guarantees schema validation on tool names and inputs

                - `BetaComputerToolset20260801 object`

                  The computer toolset: a single `tools[]` entry (carrying no
                  `name`) that declares the computer tool family. The model is
                  served the family's tool with any members disabled via `configs`
                  removed from its schema. Every member is enabled by default, zoom
                  included. The single-tool options `display_number` and
                  `enable_zoom` are not fields of a toolset entry — it carries only
                  `type`, `configs`, and `cache_control`; zoom is controlled
                  via `configs.zoom.enabled`.

                  - `type: "computer_toolset_20260801"`

                  - `cache_control: optional BetaCacheControlEphemeral or null`

                    Create a cache control breakpoint at this content block.

                  - `configs: optional BetaComputerToolsetConfigs or null`

                    Sparse per-member overrides, keyed by member name. Absent, null, and {} are equivalent; a member's defaults apply wherever its key is absent.

                    - `type: optional BetaComputerTypeConfig or null`

                      `type`'s config overrides.

                      - `defer_loading: optional boolean or null`

                        Defer loading for this member. Must resolve to the same value on every enabled member of the toolset.

                      - `enabled: optional boolean or null`

                        Whether this member is offered to the model. Default is per member, per the toolset's documentation. A member whose enabled resolves false is withheld from the served schema.

                    - `cursor_position: optional BetaComputerCursorPositionConfig or null`

                      `cursor_position`'s config overrides.

                      - `defer_loading: optional boolean or null`

                        Defer loading for this member. Must resolve to the same value on every enabled member of the toolset.

                      - `enabled: optional boolean or null`

                        Whether this member is offered to the model. Default is per member, per the toolset's documentation. A member whose enabled resolves false is withheld from the served schema.

                    - `double_click: optional BetaComputerDoubleClickConfig or null`

                      `double_click`'s config overrides.

                      - `defer_loading: optional boolean or null`

                        Defer loading for this member. Must resolve to the same value on every enabled member of the toolset.

                      - `enabled: optional boolean or null`

                        Whether this member is offered to the model. Default is per member, per the toolset's documentation. A member whose enabled resolves false is withheld from the served schema.

                    - `hold_key: optional BetaComputerHoldKeyConfig or null`

                      `hold_key`'s config overrides.

                      - `defer_loading: optional boolean or null`

                        Defer loading for this member. Must resolve to the same value on every enabled member of the toolset.

                      - `enabled: optional boolean or null`

                        Whether this member is offered to the model. Default is per member, per the toolset's documentation. A member whose enabled resolves false is withheld from the served schema.

                    - `key: optional BetaComputerKeyConfig or null`

                      `key`'s config overrides.

                      - `defer_loading: optional boolean or null`

                        Defer loading for this member. Must resolve to the same value on every enabled member of the toolset.

                      - `enabled: optional boolean or null`

                        Whether this member is offered to the model. Default is per member, per the toolset's documentation. A member whose enabled resolves false is withheld from the served schema.

                    - `left_click: optional BetaComputerLeftClickConfig or null`

                      `left_click`'s config overrides.

                      - `defer_loading: optional boolean or null`

                        Defer loading for this member. Must resolve to the same value on every enabled member of the toolset.

                      - `enabled: optional boolean or null`

                        Whether this member is offered to the model. Default is per member, per the toolset's documentation. A member whose enabled resolves false is withheld from the served schema.

                    - `left_click_drag: optional BetaComputerLeftClickDragConfig or null`

                      `left_click_drag`'s config overrides.

                      - `defer_loading: optional boolean or null`

                        Defer loading for this member. Must resolve to the same value on every enabled member of the toolset.

                      - `enabled: optional boolean or null`

                        Whether this member is offered to the model. Default is per member, per the toolset's documentation. A member whose enabled resolves false is withheld from the served schema.

                    - `left_mouse_down: optional BetaComputerLeftMouseDownConfig or null`

                      `left_mouse_down`'s config overrides.

                      - `defer_loading: optional boolean or null`

                        Defer loading for this member. Must resolve to the same value on every enabled member of the toolset.

                      - `enabled: optional boolean or null`

                        Whether this member is offered to the model. Default is per member, per the toolset's documentation. A member whose enabled resolves false is withheld from the served schema.

                    - `left_mouse_up: optional BetaComputerLeftMouseUpConfig or null`

                      `left_mouse_up`'s config overrides.

                      - `defer_loading: optional boolean or null`

                        Defer loading for this member. Must resolve to the same value on every enabled member of the toolset.

                      - `enabled: optional boolean or null`

                        Whether this member is offered to the model. Default is per member, per the toolset's documentation. A member whose enabled resolves false is withheld from the served schema.

                    - `middle_click: optional BetaComputerMiddleClickConfig or null`

                      `middle_click`'s config overrides.

                      - `defer_loading: optional boolean or null`

                        Defer loading for this member. Must resolve to the same value on every enabled member of the toolset.

                      - `enabled: optional boolean or null`

                        Whether this member is offered to the model. Default is per member, per the toolset's documentation. A member whose enabled resolves false is withheld from the served schema.

                    - `mouse_move: optional BetaComputerMouseMoveConfig or null`

                      `mouse_move`'s config overrides.

                      - `defer_loading: optional boolean or null`

                        Defer loading for this member. Must resolve to the same value on every enabled member of the toolset.

                      - `enabled: optional boolean or null`

                        Whether this member is offered to the model. Default is per member, per the toolset's documentation. A member whose enabled resolves false is withheld from the served schema.

                    - `right_click: optional BetaComputerRightClickConfig or null`

                      `right_click`'s config overrides.

                      - `defer_loading: optional boolean or null`

                        Defer loading for this member. Must resolve to the same value on every enabled member of the toolset.

                      - `enabled: optional boolean or null`

                        Whether this member is offered to the model. Default is per member, per the toolset's documentation. A member whose enabled resolves false is withheld from the served schema.

                    - `screenshot: optional BetaComputerScreenshotConfig or null`

                      `screenshot`'s config overrides.

                      - `defer_loading: optional boolean or null`

                        Defer loading for this member. Must resolve to the same value on every enabled member of the toolset.

                      - `enabled: optional boolean or null`

                        Whether this member is offered to the model. Default is per member, per the toolset's documentation. A member whose enabled resolves false is withheld from the served schema.

                    - `scroll: optional BetaComputerScrollConfig or null`

                      `scroll`'s config overrides.

                      - `defer_loading: optional boolean or null`

                        Defer loading for this member. Must resolve to the same value on every enabled member of the toolset.

                      - `enabled: optional boolean or null`

                        Whether this member is offered to the model. Default is per member, per the toolset's documentation. A member whose enabled resolves false is withheld from the served schema.

                    - `triple_click: optional BetaComputerTripleClickConfig or null`

                      `triple_click`'s config overrides.

                      - `defer_loading: optional boolean or null`

                        Defer loading for this member. Must resolve to the same value on every enabled member of the toolset.

                      - `enabled: optional boolean or null`

                        Whether this member is offered to the model. Default is per member, per the toolset's documentation. A member whose enabled resolves false is withheld from the served schema.

                    - `wait: optional BetaComputerWaitConfig or null`

                      `wait`'s config overrides.

                      - `defer_loading: optional boolean or null`

                        Defer loading for this member. Must resolve to the same value on every enabled member of the toolset.

                      - `enabled: optional boolean or null`

                        Whether this member is offered to the model. Default is per member, per the toolset's documentation. A member whose enabled resolves false is withheld from the served schema.

                    - `zoom: optional BetaComputerZoomConfig or null`

                      `zoom`'s config overrides.

                      - `defer_loading: optional boolean or null`

                        Defer loading for this member. Must resolve to the same value on every enabled member of the toolset.

                      - `enabled: optional boolean or null`

                        Whether this member is offered to the model. Default is per member, per the toolset's documentation. A member whose enabled resolves false is withheld from the served schema.

                - `BetaToolTextEditor20250124 object`

                  - `type: "text_editor_20250124"`

                  - `name: "str_replace_editor"`

                    Name of the tool.

                    This is how the tool will be called by the model and in `tool_use` blocks.

                  - `allowed_callers: optional array of "direct" or "code_execution_20250825" or "code_execution_20260120" or "code_execution_20260521"`

                    - `"direct"`

                    - `"code_execution_20250825"`

                    - `"code_execution_20260120"`

                    - `"code_execution_20260521"`

                  - `cache_control: optional BetaCacheControlEphemeral or null`

                    Create a cache control breakpoint at this content block.

                  - `defer_loading: optional boolean`

                    If true, tool will not be included in initial system prompt. Only loaded when returned via tool_reference from tool search.

                  - `input_examples: optional array of map[unknown]`

                  - `strict: optional boolean`

                    When true, guarantees schema validation on tool names and inputs

                - `BetaToolTextEditor20250429 object`

                  - `type: "text_editor_20250429"`

                  - `name: "str_replace_based_edit_tool"`

                    Name of the tool.

                    This is how the tool will be called by the model and in `tool_use` blocks.

                  - `allowed_callers: optional array of "direct" or "code_execution_20250825" or "code_execution_20260120" or "code_execution_20260521"`

                    - `"direct"`

                    - `"code_execution_20250825"`

                    - `"code_execution_20260120"`

                    - `"code_execution_20260521"`

                  - `cache_control: optional BetaCacheControlEphemeral or null`

                    Create a cache control breakpoint at this content block.

                  - `defer_loading: optional boolean`

                    If true, tool will not be included in initial system prompt. Only loaded when returned via tool_reference from tool search.

                  - `input_examples: optional array of map[unknown]`

                  - `strict: optional boolean`

                    When true, guarantees schema validation on tool names and inputs

                - `BetaToolTextEditor20250728 object`

                  - `type: "text_editor_20250728"`

                  - `name: "str_replace_based_edit_tool"`

                    Name of the tool.

                    This is how the tool will be called by the model and in `tool_use` blocks.

                  - `allowed_callers: optional array of "direct" or "code_execution_20250825" or "code_execution_20260120" or "code_execution_20260521"`

                    - `"direct"`

                    - `"code_execution_20250825"`

                    - `"code_execution_20260120"`

                    - `"code_execution_20260521"`

                  - `cache_control: optional BetaCacheControlEphemeral or null`

                    Create a cache control breakpoint at this content block.

                  - `defer_loading: optional boolean`

                    If true, tool will not be included in initial system prompt. Only loaded when returned via tool_reference from tool search.

                  - `input_examples: optional array of map[unknown]`

                  - `max_characters: optional number or null`

                    Maximum number of characters to display when viewing a file. If not specified, defaults to displaying the full file.

                    minimum: 1

                  - `strict: optional boolean`

                    When true, guarantees schema validation on tool names and inputs

                - `BetaWebSearchTool20250305 object`

                  - `type: "web_search_20250305"`

                  - `name: "web_search"`

                    Name of the tool.

                    This is how the tool will be called by the model and in `tool_use` blocks.

                  - `allowed_callers: optional array of "direct" or "code_execution_20250825" or "code_execution_20260120" or "code_execution_20260521"`

                    - `"direct"`

                    - `"code_execution_20250825"`

                    - `"code_execution_20260120"`

                    - `"code_execution_20260521"`

                  - `allowed_domains: optional array of string or null`

                    If provided, only these domains will be included in results. Cannot be used alongside `blocked_domains`.

                  - `blocked_domains: optional array of string or null`

                    If provided, these domains will never appear in results. Cannot be used alongside `allowed_domains`.

                  - `cache_control: optional BetaCacheControlEphemeral or null`

                    Create a cache control breakpoint at this content block.

                  - `defer_loading: optional boolean`

                    If true, tool will not be included in initial system prompt. Only loaded when returned via tool_reference from tool search.

                  - `max_uses: optional number or null`

                    Maximum number of times the tool can be used in the API request.

                    minimum: 1

                  - `strict: optional boolean`

                    When true, guarantees schema validation on tool names and inputs

                  - `user_location: optional BetaUserLocation or null`

                    Parameters for the user's location. Used to provide more relevant search results.

                    - `type: "approximate"`

                    - `city: optional string or null`

                      The city of the user.

                      minLength: 1, maxLength: 255

                    - `country: optional string or null`

                      The two letter [ISO country code](https://en.wikipedia.org/wiki/ISO_3166-1_alpha-2) of the user.

                      minLength: 2, maxLength: 2

                    - `region: optional string or null`

                      The region of the user.

                      minLength: 1, maxLength: 255

                    - `timezone: optional string or null`

                      The [IANA timezone](https://nodatime.org/TimeZones) of the user.

                      minLength: 1, maxLength: 255

                - `BetaWebFetchTool20250910 object`

                  - `type: "web_fetch_20250910"`

                  - `name: "web_fetch"`

                    Name of the tool.

                    This is how the tool will be called by the model and in `tool_use` blocks.

                  - `allowed_callers: optional array of "direct" or "code_execution_20250825" or "code_execution_20260120" or "code_execution_20260521"`

                    - `"direct"`

                    - `"code_execution_20250825"`

                    - `"code_execution_20260120"`

                    - `"code_execution_20260521"`

                  - `allowed_domains: optional array of string or null`

                    List of domains to allow fetching from

                  - `blocked_domains: optional array of string or null`

                    List of domains to block fetching from

                  - `cache_control: optional BetaCacheControlEphemeral or null`

                    Create a cache control breakpoint at this content block.

                  - `citations: optional BetaCitationsConfigParam or null`

                    Citations configuration for fetched documents. Citations are disabled by default.

                  - `defer_loading: optional boolean`

                    If true, tool will not be included in initial system prompt. Only loaded when returned via tool_reference from tool search.

                  - `max_content_tokens: optional number or null`

                    Maximum number of tokens used by including web page text content in the context. The limit is approximate and does not apply to binary content such as PDFs.

                    minimum: 1

                  - `max_uses: optional number or null`

                    Maximum number of times the tool can be used in the API request.

                    minimum: 1

                  - `strict: optional boolean`

                    When true, guarantees schema validation on tool names and inputs

                  - `url_sources: optional BetaWebFetchURLSources or null`

                    Which sources contribute to the set of URLs the tool may fetch. Omitted means every source.

                    - `client_tool_results: optional BetaWebFetchURLSourceAll or BetaWebFetchURLSourceNone or BetaWebFetchURLSourceOnly or BetaWebFetchURLSourceExcept`

                      Which client tools' results contribute fetchable URLs: "all", "none", or an only or except list of client tool names from tools[].

                      - `BetaWebFetchURLSourceAll object`

                        The `url_sources` variant under which a source contributes in
                        full: every result of the tool filter's source, or all user input.

                        - `type: "all"`

                      - `BetaWebFetchURLSourceNone object`

                        The `url_sources` variant under which a source contributes nothing:
                        no result of the tool filter's source, or no user input.

                        - `type: "none"`

                      - `BetaWebFetchURLSourceOnly object`

                        The tool filter variant under which only the named tools' results
                        contribute.

                        - `type: "only"`

                        - `tools: array of BetaWebFetchURLSourceToolReference`

                          - `type: "tool_reference"`

                          - `name: string`

                      - `BetaWebFetchURLSourceExcept object`

                        The tool filter variant under which every result but the named
                        tools' contributes.

                        - `type: "except"`

                        - `tools: array of BetaWebFetchURLSourceToolReference`

                          - `type: "tool_reference"`

                          - `name: string`

                    - `server_tool_results: optional BetaWebFetchURLSourceAll or BetaWebFetchURLSourceNone or BetaWebFetchURLSourceOnly or BetaWebFetchURLSourceExcept`

                      Which server tools' results contribute fetchable URLs: "all", "none", or an only or except list of server tool names from tools[]; only web_search and web_fetch results ever contribute.

                      - `BetaWebFetchURLSourceAll object`

                        The `url_sources` variant under which a source contributes in
                        full: every result of the tool filter's source, or all user input.

                      - `BetaWebFetchURLSourceNone object`

                        The `url_sources` variant under which a source contributes nothing:
                        no result of the tool filter's source, or no user input.

                      - `BetaWebFetchURLSourceOnly object`

                        The tool filter variant under which only the named tools' results
                        contribute.

                      - `BetaWebFetchURLSourceExcept object`

                        The tool filter variant under which every result but the named
                        tools' contributes.

                    - `user_input: optional BetaWebFetchURLSourceAll or BetaWebFetchURLSourceNone`

                      Whether URLs in user messages are fetchable: "all" or "none".

                      - `BetaWebFetchURLSourceAll object`

                        The `url_sources` variant under which a source contributes in
                        full: every result of the tool filter's source, or all user input.

                      - `BetaWebFetchURLSourceNone object`

                        The `url_sources` variant under which a source contributes nothing:
                        no result of the tool filter's source, or no user input.

                - `BetaWebSearchTool20260209 object`

                  - `type: "web_search_20260209"`

                  - `name: "web_search"`

                    Name of the tool.

                    This is how the tool will be called by the model and in `tool_use` blocks.

                  - `allowed_callers: optional array of "direct" or "code_execution_20250825" or "code_execution_20260120" or "code_execution_20260521"`

                    - `"direct"`

                    - `"code_execution_20250825"`

                    - `"code_execution_20260120"`

                    - `"code_execution_20260521"`

                  - `allowed_domains: optional array of string or null`

                    If provided, only these domains will be included in results. Cannot be used alongside `blocked_domains`.

                  - `blocked_domains: optional array of string or null`

                    If provided, these domains will never appear in results. Cannot be used alongside `allowed_domains`.

                  - `cache_control: optional BetaCacheControlEphemeral or null`

                    Create a cache control breakpoint at this content block.

                  - `defer_loading: optional boolean`

                    If true, tool will not be included in initial system prompt. Only loaded when returned via tool_reference from tool search.

                  - `max_uses: optional number or null`

                    Maximum number of times the tool can be used in the API request.

                    minimum: 1

                  - `strict: optional boolean`

                    When true, guarantees schema validation on tool names and inputs

                  - `user_location: optional BetaUserLocation or null`

                    Parameters for the user's location. Used to provide more relevant search results.

                - `BetaWebFetchTool20260209 object`

                  - `type: "web_fetch_20260209"`

                  - `name: "web_fetch"`

                    Name of the tool.

                    This is how the tool will be called by the model and in `tool_use` blocks.

                  - `allowed_callers: optional array of "direct" or "code_execution_20250825" or "code_execution_20260120" or "code_execution_20260521"`

                    - `"direct"`

                    - `"code_execution_20250825"`

                    - `"code_execution_20260120"`

                    - `"code_execution_20260521"`

                  - `allowed_domains: optional array of string or null`

                    List of domains to allow fetching from

                  - `blocked_domains: optional array of string or null`

                    List of domains to block fetching from

                  - `cache_control: optional BetaCacheControlEphemeral or null`

                    Create a cache control breakpoint at this content block.

                  - `citations: optional BetaCitationsConfigParam or null`

                    Citations configuration for fetched documents. Citations are disabled by default.

                  - `defer_loading: optional boolean`

                    If true, tool will not be included in initial system prompt. Only loaded when returned via tool_reference from tool search.

                  - `max_content_tokens: optional number or null`

                    Maximum number of tokens used by including web page text content in the context. The limit is approximate and does not apply to binary content such as PDFs.

                    minimum: 1

                  - `max_uses: optional number or null`

                    Maximum number of times the tool can be used in the API request.

                    minimum: 1

                  - `strict: optional boolean`

                    When true, guarantees schema validation on tool names and inputs

                  - `url_sources: optional BetaWebFetchURLSources or null`

                    Which sources contribute to the set of URLs the tool may fetch. Omitted means every source.

                - `BetaWebFetchTool20260309 object`

                  Web fetch tool with use_cache parameter for bypassing cached content.

                  - `type: "web_fetch_20260309"`

                  - `name: "web_fetch"`

                    Name of the tool.

                    This is how the tool will be called by the model and in `tool_use` blocks.

                  - `allowed_callers: optional array of "direct" or "code_execution_20250825" or "code_execution_20260120" or "code_execution_20260521"`

                    - `"direct"`

                    - `"code_execution_20250825"`

                    - `"code_execution_20260120"`

                    - `"code_execution_20260521"`

                  - `allowed_domains: optional array of string or null`

                    List of domains to allow fetching from

                  - `blocked_domains: optional array of string or null`

                    List of domains to block fetching from

                  - `cache_control: optional BetaCacheControlEphemeral or null`

                    Create a cache control breakpoint at this content block.

                  - `citations: optional BetaCitationsConfigParam or null`

                    Citations configuration for fetched documents. Citations are disabled by default.

                  - `defer_loading: optional boolean`

                    If true, tool will not be included in initial system prompt. Only loaded when returned via tool_reference from tool search.

                  - `max_content_tokens: optional number or null`

                    Maximum number of tokens used by including web page text content in the context. The limit is approximate and does not apply to binary content such as PDFs.

                    minimum: 1

                  - `max_uses: optional number or null`

                    Maximum number of times the tool can be used in the API request.

                    minimum: 1

                  - `strict: optional boolean`

                    When true, guarantees schema validation on tool names and inputs

                  - `url_sources: optional BetaWebFetchURLSources or null`

                    Which sources contribute to the set of URLs the tool may fetch. Omitted means every source.

                  - `use_cache: optional boolean`

                    Whether to use cached content. Set to false to bypass the cache and fetch fresh content. Only set to false when the user explicitly requests fresh content or when fetching rapidly-changing sources.

                - `BetaWebSearchTool20260318 object`

                  - `type: "web_search_20260318"`

                  - `name: "web_search"`

                    Name of the tool.

                    This is how the tool will be called by the model and in `tool_use` blocks.

                  - `allowed_callers: optional array of "direct" or "code_execution_20250825" or "code_execution_20260120" or "code_execution_20260521"`

                    - `"direct"`

                    - `"code_execution_20250825"`

                    - `"code_execution_20260120"`

                    - `"code_execution_20260521"`

                  - `allowed_domains: optional array of string or null`

                    If provided, only these domains will be included in results. Cannot be used alongside `blocked_domains`.

                  - `blocked_domains: optional array of string or null`

                    If provided, these domains will never appear in results. Cannot be used alongside `allowed_domains`.

                  - `cache_control: optional BetaCacheControlEphemeral or null`

                    Create a cache control breakpoint at this content block.

                  - `defer_loading: optional boolean`

                    If true, tool will not be included in initial system prompt. Only loaded when returned via tool_reference from tool search.

                  - `max_uses: optional number or null`

                    Maximum number of times the tool can be used in the API request.

                    minimum: 1

                  - `response_inclusion: optional "full" or "excluded"`

                    How this tool's result blocks appear in the API response when the result was consumed by a completed code_execution call in the same turn. 'full' returns the complete content (default). 'excluded' drops the nested server_tool_use and result block pair entirely. Results from direct calls, or from code_execution calls that paused before completing, are always returned in full so they can be sent back on the next turn.

                    - `"full"`

                    - `"excluded"`

                  - `strict: optional boolean`

                    When true, guarantees schema validation on tool names and inputs

                  - `user_location: optional BetaUserLocation or null`

                    Parameters for the user's location. Used to provide more relevant search results.

                - `BetaWebFetchTool20260318 object`

                  - `type: "web_fetch_20260318"`

                  - `name: "web_fetch"`

                    Name of the tool.

                    This is how the tool will be called by the model and in `tool_use` blocks.

                  - `allowed_callers: optional array of "direct" or "code_execution_20250825" or "code_execution_20260120" or "code_execution_20260521"`

                    - `"direct"`

                    - `"code_execution_20250825"`

                    - `"code_execution_20260120"`

                    - `"code_execution_20260521"`

                  - `allowed_domains: optional array of string or null`

                    List of domains to allow fetching from

                  - `blocked_domains: optional array of string or null`

                    List of domains to block fetching from

                  - `cache_control: optional BetaCacheControlEphemeral or null`

                    Create a cache control breakpoint at this content block.

                  - `citations: optional BetaCitationsConfigParam or null`

                    Citations configuration for fetched documents. Citations are disabled by default.

                  - `defer_loading: optional boolean`

                    If true, tool will not be included in initial system prompt. Only loaded when returned via tool_reference from tool search.

                  - `max_content_tokens: optional number or null`

                    Maximum number of tokens used by including web page text content in the context. The limit is approximate and does not apply to binary content such as PDFs.

                    minimum: 1

                  - `max_uses: optional number or null`

                    Maximum number of times the tool can be used in the API request.

                    minimum: 1

                  - `response_inclusion: optional "full" or "excluded"`

                    How this tool's result blocks appear in the API response when the result was consumed by a completed code_execution call in the same turn. 'full' returns the complete content (default). 'excluded' drops the nested server_tool_use and result block pair entirely. Results from direct calls, or from code_execution calls that paused before completing, are always returned in full so they can be sent back on the next turn.

                    - `"full"`

                    - `"excluded"`

                  - `strict: optional boolean`

                    When true, guarantees schema validation on tool names and inputs

                  - `url_sources: optional BetaWebFetchURLSources or null`

                    Which sources contribute to the set of URLs the tool may fetch. Omitted means every source.

                  - `use_cache: optional boolean`

                    Whether to use cached content. Set to false to bypass the cache and fetch fresh content. Only set to false when the user explicitly requests fresh content or when fetching rapidly-changing sources.

                - `BetaAdvisorTool20260301 object`

                  - `type: "advisor_20260301"`

                  - `model: Model`

                    The model that will complete your prompt.

                    See [models](https://docs.anthropic.com/en/docs/models-overview) for additional details and options.

                    - `"claude-opus-5-6"`

                      Powerful intelligence for coding, knowledge work, and long-running agents

                    - `"claude-sonnet-5-6"`

                      Efficient model for coding and agents

                    - `"claude-fable-5-2"`

                      Built for the most ambitious work in coding, enterprise workflows, and the sciences

                    - `"claude-mythos-5-2"`

                      Built for the most demanding cybersecurity and life sciences research, available through verification programs

                    - `"claude-haiku-5-5"`

                      Fastest model for high-volume, real-time tasks

                    - `"claude-sonnet-5-5"`

                      Efficient model for coding and agents

                    - `"claude-fable-5-1"`

                      Frontier intelligence for ambitious tasks across coding, scientific discovery, and enterprise workflows

                    - `"claude-opus-5-5"`

                      Powerful intelligence for coding, knowledge work, and long-running agents

                    - `"claude-mythos-5-1"`

                      Our most capable model for cybersecurity and biology research, available through trusted access programs

                    - `"claude-sonnet-5"`

                      Efficient model for coding and agents

                    - `"claude-fable-5"`

                      Next generation of intelligence for the hardest knowledge work and coding problems

                    - `"claude-mythos-5"`

                      Most capable model for cybersecurity and biology research

                    - `"claude-opus-5"`

                      Powerful intelligence for long-running agents and coding

                    - `"claude-opus-4-8"`

                      Powerful intelligence for long-running agents and coding

                    - `"claude-opus-4-7"`

                      Powerful intelligence for long-running agents and coding

                    - `"claude-opus-4-6"`

                      Powerful intelligence for long-running agents and coding

                    - `"claude-sonnet-4-6"`

                      Best combination of speed and intelligence

                    - `"claude-haiku-4-5"`

                    - `"claude-haiku-4-5-20251001"`

                    - `"claude-opus-4-5"`

                      **Deprecated**: Will reach end-of-life on January 22, 2027. Please migrate to claude-opus-5-5. Visit https://docs.anthropic.com/en/docs/resources/model-deprecations for more information.

                      Powerful intelligence for long-running agents and coding

                    - `"claude-opus-4-5-20251101"`

                      **Deprecated**: Will reach end-of-life on January 22, 2027. Please migrate to claude-opus-5-5. Visit https://docs.anthropic.com/en/docs/resources/model-deprecations for more information.

                      Powerful intelligence for long-running agents and coding

                    - `string`

                  - `name: "advisor"`

                    Name of the tool.

                    This is how the tool will be called by the model and in `tool_use` blocks.

                  - `allowed_callers: optional array of "direct" or "code_execution_20250825" or "code_execution_20260120" or "code_execution_20260521"`

                    - `"direct"`

                    - `"code_execution_20250825"`

                    - `"code_execution_20260120"`

                    - `"code_execution_20260521"`

                  - `cache_control: optional BetaCacheControlEphemeral or null`

                    Create a cache control breakpoint at this content block.

                  - `caching: optional BetaCacheControlEphemeral or null`

                    Caching for the advisor's own prompt. When set, each advisor call writes a cache entry at the given TTL so subsequent calls in the same conversation read the stable prefix. When omitted, the advisor prompt is not cached.

                  - `defer_loading: optional boolean`

                    If true, tool will not be included in initial system prompt. Only loaded when returned via tool_reference from tool search.

                  - `max_tokens: optional number or null`

                    Bounds the advisor's total output (thinking + text) per call. When the advisor hits this cap, the returned advisor_result or advisor_redacted_result block carries stop_reason='max_tokens', and a truncation note is appended to the advice text the worker model sees (inside the encrypted blob in redacted mode). When set, the API also passes the advisor its remaining-token budget, so the advisor shapes its output toward the cap. When omitted, the advisor model's default output cap applies and the API doesn't pass a budget.

                    minimum: 1024

                  - `max_uses: optional number or null`

                    Maximum number of times the tool can be used in the API request.

                    minimum: 1

                  - `strict: optional boolean`

                    When true, guarantees schema validation on tool names and inputs

                - `BetaToolSearchToolBM25_20251119 object`

                  - `type: "tool_search_tool_bm25_20251119" or "tool_search_tool_bm25"`

                    - `"tool_search_tool_bm25_20251119"`

                    - `"tool_search_tool_bm25"`

                  - `name: "tool_search_tool_bm25"`

                    Name of the tool.

                    This is how the tool will be called by the model and in `tool_use` blocks.

                  - `allowed_callers: optional array of "direct" or "code_execution_20250825" or "code_execution_20260120" or "code_execution_20260521"`

                    - `"direct"`

                    - `"code_execution_20250825"`

                    - `"code_execution_20260120"`

                    - `"code_execution_20260521"`

                  - `cache_control: optional BetaCacheControlEphemeral or null`

                    Create a cache control breakpoint at this content block.

                  - `defer_loading: optional boolean`

                    If true, tool will not be included in initial system prompt. Only loaded when returned via tool_reference from tool search.

                  - `strict: optional boolean`

                    When true, guarantees schema validation on tool names and inputs

                - `BetaToolSearchToolRegex20251119 object`

                  - `type: "tool_search_tool_regex_20251119" or "tool_search_tool_regex"`

                    - `"tool_search_tool_regex_20251119"`

                    - `"tool_search_tool_regex"`

                  - `name: "tool_search_tool_regex"`

                    Name of the tool.

                    This is how the tool will be called by the model and in `tool_use` blocks.

                  - `allowed_callers: optional array of "direct" or "code_execution_20250825" or "code_execution_20260120" or "code_execution_20260521"`

                    - `"direct"`

                    - `"code_execution_20250825"`

                    - `"code_execution_20260120"`

                    - `"code_execution_20260521"`

                  - `cache_control: optional BetaCacheControlEphemeral or null`

                    Create a cache control breakpoint at this content block.

                  - `defer_loading: optional boolean`

                    If true, tool will not be included in initial system prompt. Only loaded when returned via tool_reference from tool search.

                  - `strict: optional boolean`

                    When true, guarantees schema validation on tool names and inputs

                - `BetaMCPToolset object`

                  Configuration for a group of tools from an MCP server.

                  Allows configuring enabled status and defer_loading for all tools
                  from an MCP server, with optional per-tool overrides.

                  - `type: "mcp_toolset"`

                  - `mcp_server_name: string`

                    Name of the MCP server to configure tools for

                    minLength: 1, maxLength: 255

                  - `cache_control: optional BetaCacheControlEphemeral or null`

                    Create a cache control breakpoint at this content block.

                  - `configs: optional map[BetaMCPToolConfig] or null`

                    Configuration overrides for specific tools, keyed by tool name

                    - `defer_loading: optional boolean`

                    - `enabled: optional boolean`

                  - `default_config: optional BetaMCPToolDefaultConfig`

                    Default configuration applied to all tools from this server

                    - `defer_loading: optional boolean`

                    - `enabled: optional boolean`

                  - `tools: optional array of BetaMCPToolParam or null`

                    The server's tool listing, pinned: when present, the server is not asked for its tools before sampling and exactly these entries, with `default_config` and `configs` applied, are the toolset's tools. Copy it from the `mcp_tool_listing` block of an earlier response.

                    - `input_schema: map[unknown]`

                      The tool's input schema as the MCP server lists it, verbatim.

                    - `name: string`

                      The tool's name as the MCP server lists it (not prefixed with the server name).

                      minLength: 1

                    - `description: optional string or null`

                      The tool's description as the MCP server lists it.

                - `BetaWaitTool20261101 object`

                  The tool that the model calls when it has nothing to do until a running
                  tool call has a result.

                  Declare it from the first request of a conversation, so that `tools` does not
                  change midway. A request must declare it once `messages` holds a `tool_result`
                  whose `status` is `running`, or a later result for the same call.

                  The API does not wait. After a `wait` call, send your next request when a
                  result is ready, or when any `timeout_seconds` in the `wait` call's input or
                  your `max_wait_seconds` has passed. In that request, answer the `wait` call
                  with a `tool_result` of its own, and send each ready result as a `tool_result`
                  with the `tool_use_id` of the call that it belongs to.

                  - `type: "wait_20261101"`

                  - `name: "wait"`

                    Name of the tool.

                    This is how the tool will be called by the model and in `tool_use` blocks.

                  - `cache_control: optional BetaCacheControlEphemeral or null`

                    Create a cache control breakpoint at this content block.

                  - `max_wait_seconds: optional number`

                    The longest that one wait may last, in seconds. The model is told this limit. The API does not enforce it, so your code must end the wait.

                    minimum: 1, maximum: 86400

          - `cache_control: optional BetaCacheControlEphemeral or null`

            Create a cache control breakpoint at this content block.

        - `BetaRequestToolRemovalBlock object`

          Mid-conversation directive to withdraw a tool.

          `tool` references a tool (or MCP toolset) by name: one declared in the
          request's `tools` or defined earlier in `messages`. It is no longer
          offered to the model from this point in the conversation onward.

          - `type: "tool_removal"`

          - `tool: BetaToolChangeToolReference or BetaToolChangeMCPToolReference or BetaToolChangeMCPToolsetReference`

            - `BetaToolChangeToolReference object`

              Reference to a single tool, by the name the model uses to call it: a
              tool declared in `tools` or defined by an earlier `tool_addition`
              block. Does not accept the composed `{server}_{name}` form the server
              assigns to MCP-resolved tools; use `mcp_tool_reference` or
              `mcp_toolset_reference` for those.

            - `BetaToolChangeMCPToolReference object`

              Reference to a single MCP tool by its server and remote name; the
              same `server_name`/`name` pair `mcp_tool_use` carries.

            - `BetaToolChangeMCPToolsetReference object`

              Reference to every tool in the named MCP server's toolset.

          - `cache_control: optional BetaCacheControlEphemeral or null`

            Create a cache control breakpoint at this content block.

    - `BetaRequestToolAdditionBlock object`

      Mid-conversation directive to make a tool available.

      `tool` is a reference to a tool (or MCP toolset) declared in the
      request's `tools`. Under the `inline-tools-2026-09-15` beta it may
      instead be a reference to a tool defined earlier in `messages`, or a
      `tool_definition` object that carries an inline tool definition in
      `definition` (the same object a `tools` entry holds). An `mcp_toolset`
      definition also requires `mcp-client-2026-09-15` or a later MCP beta. The tool is
      offered to the model from this point in the conversation onward.

    - `BetaRequestToolRemovalBlock object`

      Mid-conversation directive to withdraw a tool.

      `tool` references a tool (or MCP toolset) by name: one declared in the
      request's `tools` or defined earlier in `messages`. It is no longer
      offered to the model from this point in the conversation onward.

    - `BetaMCPToolListingBlockParam object`

      The tool listing an MCP server returned while an earlier response was
      produced, as that response carried it. Send the assistant message back
      unchanged, this block included, and the server uses this listing for the
      matching `mcp_toolset` instead of asking the MCP server again.

      - `type: "mcp_tool_listing"`

      - `mcp_server_name: string`

        The name of the MCP server this listing came from, as `mcp_servers` declares it.

        minLength: 1, maxLength: 255

      - `tools: array of BetaMCPToolParam`

        The server's tools, exactly as the response listed them.

        - `input_schema: map[unknown]`

          The tool's input schema as the MCP server lists it, verbatim.

        - `name: string`

          The tool's name as the MCP server lists it (not prefixed with the server name).

          minLength: 1

        - `description: optional string or null`

          The tool's description as the MCP server lists it.

    - `BetaFallbackBlockParam object`

      A `fallback` block echoed back from a prior response.

      Accepted in `messages[].content` and not rendered into the prompt; not
      validated against the request's `fallbacks` chain or top-level `model`.

      When you send the assistant turn back, keep this block in its
      original position. The block marks the boundary between content produced
      before and after a fallback hop, and the server relies on that boundary
      to validate the turn: when thinking runs flank the boundary, omitting
      the block merges them into one span the server cannot validate (the
      request is rejected), and moving it into the middle of a single run is
      likewise rejected; between non-thinking blocks the block's placement has
      no effect on thinking validation.

      Some blocks from before the turn's final `fallback` block must be left
      out when you send the turn back, and no `tool_result` is sent for a
      `tool_use` block you left out.

      See the [refusals and fallback guide](https://platform.claude.com/docs/en/build-with-claude/refusals-and-fallback?sdk=http#continuing-the-conversation) to learn which blocks to keep.

      - `type: "fallback"`

      - `from: BetaFallbackInfoParam`

        Identifies one hop of a fallback transition.

        - `model: Model`

          The model that will complete your prompt.

          See [models](https://docs.anthropic.com/en/docs/models-overview) for additional details and options.

      - `to: BetaFallbackInfoParam`

        Identifies one hop of a fallback transition.

      - `trigger: optional unknown`

        The response block's `trigger`, echoed verbatim. Accepted and ignored by the server; any object or `null` is allowed.

### Beta Message Delta Usage

- `BetaMessageDeltaUsage object`

  - `cache_creation_input_tokens: number or null`

    The cumulative number of input tokens used to create the cache entry.

    minimum: 0

  - `cache_read_input_tokens: number or null`

    The cumulative number of input tokens read from the cache.

    minimum: 0

  - `fallback_credit: BetaFallbackCreditUsage or null`

    Outcome of the `fallback_credit_token` presented on this request.

    Present on every response to a non-batch request that carried a
    `fallback_credit_token`, in either redemption mode; absent otherwise (batch
    items accept and ignore the token and carry no outcome object).

    - `status: BetaFallbackCreditRedeemed or BetaFallbackCreditNotApplied`

      Whether the fallback-credit reprice was applied to this response's billing.

      A union discriminated on `type`. `redeemed`: the retry is billed as if
      the conversation had been on the retry model all along — including when the
      resulting shift is zero because there was nothing to move. `not_applied`:
      no reprice was applied; the arm's `reason` says why.

      - `BetaFallbackCreditRedeemed object`

        The reprice was applied: the retry is billed as if the conversation
        had been on the retry model all along.

        - `type: "redeemed"`

          default: redeemed

      - `BetaFallbackCreditNotApplied object`

        No reprice was applied; `reason` says why.

        - `type: "not_applied"`

          default: not_applied

        - `reason: "body_mismatch" or "continuation_excluded" or "continuation_only" or 9 more`

          Why the reprice was not applied.

          A closed enum; additions to the redemption-check vocabulary arrive as
          deliberate schema updates.

          - `"body_mismatch"`

          - `"continuation_excluded"`

          - `"continuation_only"`

          - `"expired"`

          - `"invalid_target_model"`

          - `"not_enabled"`

          - `"reprice_unavailable"`

          - `"temporarily_unavailable"`

          - `"variant_fields_present"`

          - `"wrong_organization"`

          - `"wrong_platform"`

          - `"wrong_workspace"`

        - `remove_to_redeem: optional array of string or null`

          Request fields to remove before retrying, so the retry can redeem this
          token.

          Present exactly when `reason` is `variant_fields_present` — never null,
          never an empty array; absent otherwise. Fields are named only from your own request, and only after
          the sealed variant hash matched. A served best-effort retry has already
          been billed at normal price; nothing redeems retroactively, but a corrected
          re-send inside the token's five-minute window can still redeem.

  - `input_tokens: number or null`

    The cumulative number of input tokens which were used.

    minimum: 0

  - `iterations: BetaIterationsUsage or null`

    Per-iteration token usage breakdown.

    Each entry represents one sampling iteration, with its own input/output token counts and cache statistics, discriminated by `type`. For `message` entries (model sampling iterations, such as the turns of a server-side tool use loop), this allows you to:

    - Calculate the context window size from the last `message` entry
    - Understand token accumulation across server-side tool use loops

    A `compaction` entry reports the token usage of the compaction operation itself — the server-side request that summarizes the context being closed — NOT the size of the context that was compacted away, and its token counts can be much smaller than that closed context (for example, a compaction that closes a ~200k-token context can report only a few thousand tokens). Do not derive the context window size from a `compaction` entry, even when it is the last entry. A `compaction` entry's tokens are not included in the top-level `usage` fields. When an input-token trigger is in effect (the default — 150,000 tokens unless configured otherwise), each `compaction` entry closes a context that had reached at least that threshold, though the context can exceed it by the final iteration's output and tool results.

    - `BetaMessageIterationUsage object`

      Token usage for a sampling iteration.

      - `type: "message"`

        Usage for a sampling iteration

        default: message

      - `cache_creation: BetaCacheCreation or null`

        Breakdown of cached tokens by TTL

        - `ephemeral_1h_input_tokens: number`

          The number of input tokens used to create the 1 hour cache entry.

          default: 0, minimum: 0

        - `ephemeral_5m_input_tokens: number`

          The number of input tokens used to create the 5 minute cache entry.

          default: 0, minimum: 0

      - `cache_creation_input_tokens: number`

        The number of input tokens used to create the cache entry.

        default: 0, minimum: 0

      - `cache_read_input_tokens: number`

        The number of input tokens read from the cache.

        default: 0, minimum: 0

      - `input_tokens: number`

        The number of input tokens which were used.

        minimum: 0

      - `model: Model or null`

        The model that will complete your prompt.

        See [models](https://docs.anthropic.com/en/docs/models-overview) for additional details and options.

        - `"claude-opus-5-6"`

          Powerful intelligence for coding, knowledge work, and long-running agents

        - `"claude-sonnet-5-6"`

          Efficient model for coding and agents

        - `"claude-fable-5-2"`

          Built for the most ambitious work in coding, enterprise workflows, and the sciences

        - `"claude-mythos-5-2"`

          Built for the most demanding cybersecurity and life sciences research, available through verification programs

        - `"claude-haiku-5-5"`

          Fastest model for high-volume, real-time tasks

        - `"claude-sonnet-5-5"`

          Efficient model for coding and agents

        - `"claude-fable-5-1"`

          Frontier intelligence for ambitious tasks across coding, scientific discovery, and enterprise workflows

        - `"claude-opus-5-5"`

          Powerful intelligence for coding, knowledge work, and long-running agents

        - `"claude-mythos-5-1"`

          Our most capable model for cybersecurity and biology research, available through trusted access programs

        - `"claude-sonnet-5"`

          Efficient model for coding and agents

        - `"claude-fable-5"`

          Next generation of intelligence for the hardest knowledge work and coding problems

        - `"claude-mythos-5"`

          Most capable model for cybersecurity and biology research

        - `"claude-opus-5"`

          Powerful intelligence for long-running agents and coding

        - `"claude-opus-4-8"`

          Powerful intelligence for long-running agents and coding

        - `"claude-opus-4-7"`

          Powerful intelligence for long-running agents and coding

        - `"claude-opus-4-6"`

          Powerful intelligence for long-running agents and coding

        - `"claude-sonnet-4-6"`

          Best combination of speed and intelligence

        - `"claude-haiku-4-5"`

        - `"claude-haiku-4-5-20251001"`

        - `"claude-opus-4-5"`

          **Deprecated**: Will reach end-of-life on January 22, 2027. Please migrate to claude-opus-5-5. Visit https://docs.anthropic.com/en/docs/resources/model-deprecations for more information.

          Powerful intelligence for long-running agents and coding

        - `"claude-opus-4-5-20251101"`

          **Deprecated**: Will reach end-of-life on January 22, 2027. Please migrate to claude-opus-5-5. Visit https://docs.anthropic.com/en/docs/resources/model-deprecations for more information.

          Powerful intelligence for long-running agents and coding

        - `string`

      - `output_tokens: number`

        The number of output tokens which were used.

        minimum: 0

    - `BetaCompactionIterationUsage object`

      Token usage for a compaction iteration.

      - `type: "compaction"`

        Usage for a compaction iteration

        default: compaction

      - `cache_creation: BetaCacheCreation or null`

        Breakdown of cached tokens by TTL

      - `cache_creation_input_tokens: number`

        The number of input tokens used to create the cache entry.

        default: 0, minimum: 0

      - `cache_read_input_tokens: number`

        The number of input tokens read from the cache.

        default: 0, minimum: 0

      - `input_tokens: number`

        The number of input tokens which were used.

        minimum: 0

      - `output_tokens: number`

        The number of output tokens which were used.

        minimum: 0

    - `BetaAdvisorMessageIterationUsage object`

      Token usage for an advisor sub-inference iteration.

      - `type: "advisor_message"`

        Usage for an advisor sub-inference iteration

        default: advisor_message

      - `cache_creation: BetaCacheCreation or null`

        Breakdown of cached tokens by TTL

      - `cache_creation_input_tokens: number`

        The number of input tokens used to create the cache entry.

        default: 0, minimum: 0

      - `cache_read_input_tokens: number`

        The number of input tokens read from the cache.

        default: 0, minimum: 0

      - `input_tokens: number`

        The number of input tokens which were used.

        minimum: 0

      - `model: Model`

        The model that will complete your prompt.

        See [models](https://docs.anthropic.com/en/docs/models-overview) for additional details and options.

      - `output_tokens: number`

        The number of output tokens which were used.

        minimum: 0

    - `BetaFallbackMessageIterationUsage object`

      Token usage for the fallback-model attempt of a server-side fallback request.

      The terminal entry of a fallback-served turn: when a fallback hop's
      output is the returned message, the entry for the iteration that
      completed it carries this type in place of `message`. A declined hop
      and the serving hop's earlier tool-loop iterations produce `message`
      entries. Whether a fallback model served the response is signalled by
      the presence of this entry in `usage.iterations`.

      - `type: "fallback_message"`

        Usage for the fallback-model attempt that served the response

        default: fallback_message

      - `cache_creation: BetaCacheCreation or null`

        Breakdown of cached tokens by TTL

      - `cache_creation_input_tokens: number`

        The number of input tokens used to create the cache entry.

        default: 0, minimum: 0

      - `cache_read_input_tokens: number`

        The number of input tokens read from the cache.

        default: 0, minimum: 0

      - `input_tokens: number`

        The number of input tokens which were used.

        minimum: 0

      - `model: Model`

        The model that will complete your prompt.

        See [models](https://docs.anthropic.com/en/docs/models-overview) for additional details and options.

      - `output_tokens: number`

        The number of output tokens which were used.

        minimum: 0

  - `output_tokens: number`

    The cumulative number of output tokens which were used.

  - `output_tokens_details: BetaOutputTokensDetails or null`

    Breakdown of output tokens by category.

    `output_tokens` remains the inclusive, authoritative total used for billing.
    This object provides a read-only decomposition for observability — for example,
    how many of the billed output tokens were spent on internal reasoning that may
    have been summarized before being returned to you.

    - `thinking_tokens: number`

      Number of output tokens the model generated as internal reasoning, including
      the thinking-block delimiter tokens.

      Reflects the raw reasoning the model produced, not the (possibly shorter)
      summarized thinking text returned in the response body. It may differ from the model's exact
      generation count by a small number of tokens. Always ≤ `output_tokens`;
      `output_tokens - thinking_tokens` approximates the non-reasoning output.

      default: 0, minimum: 0

  - `server_tool_use: BetaServerToolUsage or null`

    The number of server tool requests.

    - `web_fetch_requests: number`

      The number of web fetch tool requests.

      default: 0, minimum: 0

    - `web_search_requests: number`

      The number of web search tool requests.

      default: 0, minimum: 0

### Beta Message Iteration Usage

- `BetaMessageIterationUsage object`

  Token usage for a sampling iteration.

  - `type: "message"`

    Usage for a sampling iteration

    default: message

  - `cache_creation: BetaCacheCreation or null`

    Breakdown of cached tokens by TTL

    - `ephemeral_1h_input_tokens: number`

      The number of input tokens used to create the 1 hour cache entry.

      default: 0, minimum: 0

    - `ephemeral_5m_input_tokens: number`

      The number of input tokens used to create the 5 minute cache entry.

      default: 0, minimum: 0

  - `cache_creation_input_tokens: number`

    The number of input tokens used to create the cache entry.

    default: 0, minimum: 0

  - `cache_read_input_tokens: number`

    The number of input tokens read from the cache.

    default: 0, minimum: 0

  - `input_tokens: number`

    The number of input tokens which were used.

    minimum: 0

  - `model: Model or null`

    The model that will complete your prompt.

    See [models](https://docs.anthropic.com/en/docs/models-overview) for additional details and options.

    - `"claude-opus-5-6"`

      Powerful intelligence for coding, knowledge work, and long-running agents

    - `"claude-sonnet-5-6"`

      Efficient model for coding and agents

    - `"claude-fable-5-2"`

      Built for the most ambitious work in coding, enterprise workflows, and the sciences

    - `"claude-mythos-5-2"`

      Built for the most demanding cybersecurity and life sciences research, available through verification programs

    - `"claude-haiku-5-5"`

      Fastest model for high-volume, real-time tasks

    - `"claude-sonnet-5-5"`

      Efficient model for coding and agents

    - `"claude-fable-5-1"`

      Frontier intelligence for ambitious tasks across coding, scientific discovery, and enterprise workflows

    - `"claude-opus-5-5"`

      Powerful intelligence for coding, knowledge work, and long-running agents

    - `"claude-mythos-5-1"`

      Our most capable model for cybersecurity and biology research, available through trusted access programs

    - `"claude-sonnet-5"`

      Efficient model for coding and agents

    - `"claude-fable-5"`

      Next generation of intelligence for the hardest knowledge work and coding problems

    - `"claude-mythos-5"`

      Most capable model for cybersecurity and biology research

    - `"claude-opus-5"`

      Powerful intelligence for long-running agents and coding

    - `"claude-opus-4-8"`

      Powerful intelligence for long-running agents and coding

    - `"claude-opus-4-7"`

      Powerful intelligence for long-running agents and coding

    - `"claude-opus-4-6"`

      Powerful intelligence for long-running agents and coding

    - `"claude-sonnet-4-6"`

      Best combination of speed and intelligence

    - `"claude-haiku-4-5"`

    - `"claude-haiku-4-5-20251001"`

    - `"claude-opus-4-5"`

      **Deprecated**: Will reach end-of-life on January 22, 2027. Please migrate to claude-opus-5-5. Visit https://docs.anthropic.com/en/docs/resources/model-deprecations for more information.

      Powerful intelligence for long-running agents and coding

    - `"claude-opus-4-5-20251101"`

      **Deprecated**: Will reach end-of-life on January 22, 2027. Please migrate to claude-opus-5-5. Visit https://docs.anthropic.com/en/docs/resources/model-deprecations for more information.

      Powerful intelligence for long-running agents and coding

    - `string`

  - `output_tokens: number`

    The number of output tokens which were used.

    minimum: 0

### Beta Message Param

- `BetaMessageParam = BetaUserMessageParam or BetaAssistantMessageParam or BetaSystemMessageParam`

  - `BetaUserMessageParam object`

    - `content: BetaMessageContentParam`

      - `string`

      - `array of BetaContentBlockParam`

        - `BetaTextBlockParam object`

          - `type: "text"`

          - `text: string`

            minLength: 1

          - `cache_control: optional BetaCacheControlEphemeral or null`

            Create a cache control breakpoint at this content block.

            - `type: "ephemeral"`

            - `ttl: optional "5m" or "1h"`

              The time-to-live for the cache control breakpoint.

              This may be one the following values:

              - `5m`: 5 minutes
              - `1h`: 1 hour

              Defaults to `5m`. See [prompt caching pricing](https://platform.claude.com/docs/en/build-with-claude/prompt-caching?sdk=http) for details.

              - `"5m"`

              - `"1h"`

          - `citations: optional array of BetaTextCitationParam or null`

            - `BetaCitationCharLocationParam object`

              - `type: "char_location"`

              - `cited_text: string`

              - `document_index: number`

                minimum: 0

              - `document_title: string or null`

                minLength: 1, maxLength: 500

              - `end_char_index: number`

              - `start_char_index: number`

                minimum: 0

            - `BetaCitationPageLocationParam object`

              - `type: "page_location"`

              - `cited_text: string`

              - `document_index: number`

                minimum: 0

              - `document_title: string or null`

                minLength: 1, maxLength: 500

              - `end_page_number: number`

              - `start_page_number: number`

                minimum: 1

            - `BetaCitationContentBlockLocationParam object`

              - `type: "content_block_location"`

              - `cited_text: string`

                The full text of the cited block range, concatenated.

                Always equals the contents of `content[start_block_index:end_block_index]` joined together. The text block is the minimal citable unit; this field is never a substring of a single block. Not counted toward output tokens, and not counted toward input tokens when sent back in subsequent turns.

              - `document_index: number`

                minimum: 0

              - `document_title: string or null`

                minLength: 1, maxLength: 500

              - `end_block_index: number`

                Exclusive 0-based end index of the cited block range in the source's `content` array.

                Always greater than `start_block_index`; a single-block citation has `end_block_index = start_block_index + 1`.

              - `start_block_index: number`

                0-based index of the first cited block in the source's `content` array.

                minimum: 0

            - `BetaCitationWebSearchResultLocationParam object`

              - `type: "web_search_result_location"`

              - `cited_text: string`

              - `encrypted_index: string`

              - `title: string or null`

                minLength: 1, maxLength: 512

              - `url: string`

                minLength: 1

            - `BetaCitationSearchResultLocationParam object`

              - `type: "search_result_location"`

              - `cited_text: string`

                The full text of the cited block range, concatenated.

                Always equals the contents of `content[start_block_index:end_block_index]` joined together. The text block is the minimal citable unit; this field is never a substring of a single block. Not counted toward output tokens, and not counted toward input tokens when sent back in subsequent turns.

              - `end_block_index: number`

                Exclusive 0-based end index of the cited block range in the source's `content` array.

                Always greater than `start_block_index`; a single-block citation has `end_block_index = start_block_index + 1`.

              - `search_result_index: number`

                0-based index of the cited search result among all `search_result` content blocks in the request, in the order they appear across messages and tool results.

                Counted separately from `document_index`; server-side web search results are not included in this count.

                minimum: 0

              - `source: string`

              - `start_block_index: number`

                0-based index of the first cited block in the source's `content` array.

                minimum: 0

              - `title: string or null`

        - `BetaImageBlockParam object`

          - `type: "image"`

          - `source: BetaBase64ImageSource or BetaURLImageSource or BetaFileImageSource`

            - `BetaBase64ImageSource object`

              - `type: "base64"`

              - `data: string`

                format: byte

              - `media_type: "image/jpeg" or "image/png" or "image/gif" or "image/webp"`

                - `"image/jpeg"`

                - `"image/png"`

                - `"image/gif"`

                - `"image/webp"`

            - `BetaURLImageSource object`

              - `type: "url"`

              - `url: string`

            - `BetaFileImageSource object`

              - `type: "file"`

              - `file_id: string`

          - `cache_control: optional BetaCacheControlEphemeral or null`

            Create a cache control breakpoint at this content block.

          - `transformations: optional BetaImageTransformationsParam or null`

            Configures the transformations the server applies to this image before the model observes it. Each key names a condition the server transforms images for; its value selects the transformation applied. Omitted keys keep their default behavior, and an empty object is equivalent to omitting the field.

            - `oversized_image: optional "downsize" or "error"`

              What the server does when this image exceeds the model's maximum image size. `"downsize"` (the default) scales the image down to fit, which changes the dimensions the model observes without telling you. `"error"` instead rejects the request with a 400 error naming the image's dimensions and the largest dimensions that fit, so you can scale the image deliberately — your image is never silently scaled down.

              - `"downsize"`

              - `"error"`

        - `BetaRequestDocumentBlock object`

          - `type: "document"`

          - `source: BetaBase64PDFSource or BetaPlainTextSource or BetaContentBlockSource or 2 more`

            - `BetaBase64PDFSource object`

              - `type: "base64"`

              - `data: string`

                format: byte

              - `media_type: "application/pdf"`

            - `BetaPlainTextSource object`

              - `type: "text"`

              - `data: string`

              - `media_type: "text/plain"`

            - `BetaContentBlockSource object`

              - `type: "content"`

              - `content: string or array of BetaContentBlockSourceContent`

                - `string`

                - `BetaContentBlockSourceContent = array of BetaContentBlockSourceContent`

                  - `BetaTextBlockParam object`

                  - `BetaImageBlockParam object`

            - `BetaURLPDFSource object`

              - `type: "url"`

              - `url: string`

            - `BetaFileDocumentSource object`

              - `type: "file"`

              - `file_id: string`

          - `cache_control: optional BetaCacheControlEphemeral or null`

            Create a cache control breakpoint at this content block.

          - `citations: optional BetaCitationsConfigParam or null`

            - `enabled: optional boolean`

          - `context: optional string or null`

            minLength: 1

          - `title: optional string or null`

            minLength: 1, maxLength: 500

        - `BetaSearchResultBlockParam object`

          - `type: "search_result"`

          - `content: array of BetaTextBlockParam`

            - `type: "text"`

            - `text: string`

              minLength: 1

            - `cache_control: optional BetaCacheControlEphemeral or null`

              Create a cache control breakpoint at this content block.

            - `citations: optional array of BetaTextCitationParam or null`

          - `source: string`

          - `title: string`

          - `cache_control: optional BetaCacheControlEphemeral or null`

            Create a cache control breakpoint at this content block.

          - `citations: optional BetaCitationsConfigParam`

        - `BetaThinkingBlockParam object`

          - `type: "thinking"`

          - `signature: string`

            The `signature` value of this thinking block, exactly as returned by the API in a previous response. Used to verify that the block was generated by Claude.

            Thinking blocks must be passed back unmodified and in their original order; a modified block results in a 400 `invalid_request_error`.

          - `thinking: string`

            The `thinking` text of this block as returned by the API.

        - `BetaRedactedThinkingBlockParam object`

          - `type: "redacted_thinking"`

          - `data: string`

            The `data` value of this redacted thinking block, exactly as returned by the API in a previous response. Opaque and encrypted; pass it back unchanged.

        - `BetaToolUseBlockParam object`

          - `type: "tool_use"`

          - `id: string`

            pattern: ^[a-zA-Z0-9_-]+$

          - `input: map[unknown]`

          - `name: string`

            minLength: 1, maxLength: 200

          - `cache_control: optional BetaCacheControlEphemeral or null`

            Create a cache control breakpoint at this content block.

          - `caller: optional BetaDirectCaller or BetaServerToolCaller or BetaServerToolCaller20260120`

            - `BetaDirectCaller object`

              Tool invocation directly from the model.

              - `type: "direct"`

            - `BetaServerToolCaller object`

              Tool invocation generated by a server-side tool.

              - `type: "code_execution_20250825"`

              - `tool_id: string`

                pattern: ^srvtoolu_[a-zA-Z0-9_]+$

            - `BetaServerToolCaller20260120 object`

              - `type: "code_execution_20260120"`

              - `tool_id: string`

                pattern: ^srvtoolu_[a-zA-Z0-9_]+$

          - `toolset_name: optional string or null`

            For a toolset member tool_use, the toolset family this member belongs to.

            minLength: 1, maxLength: 64, pattern: ^[a-zA-Z0-9_-]+$

        - `BetaToolResultBlockParam object`

          - `type: "tool_result"`

          - `tool_use_id: string`

            pattern: ^[a-zA-Z0-9_-]+$

          - `cache_control: optional BetaCacheControlEphemeral or null`

            Create a cache control breakpoint at this content block.

          - `content: optional string or array of BetaTextBlockParam or BetaImageBlockParam or BetaSearchResultBlockParam or 3 more`

            - `string`

            - `array of BetaTextBlockParam or BetaImageBlockParam or BetaSearchResultBlockParam or 3 more`

              - `BetaTextBlockParam object`

              - `BetaImageBlockParam object`

              - `BetaSearchResultBlockParam object`

              - `BetaRequestDocumentBlock object`

              - `BetaToolReferenceBlockParam object`

                Tool reference block that can be included in tool_result content.

                - `type: "tool_reference"`

                - `tool_name: string`

                  minLength: 1, maxLength: 256, pattern: ^[a-zA-Z0-9_-]{1,256}$

                - `cache_control: optional BetaCacheControlEphemeral or null`

                  Create a cache control breakpoint at this content block.

              - `BetaBrowserStateBlockParam object`

                The caller's browser state after a browser toolset member call —
                the full inventory of open tabs, which tab is active, and any side
                effects (tabs opened, download state changes) the call produced.

                At most one per `tool_result`, only on a non-error result answering a
                browser toolset member `tool_use`. The server renders the
                model-visible text from it; the model never sees the raw fields.

                - `type: "browser_state"`

                - `tabs: array of BetaBrowserStateTabEntry`

                  All tabs open in the browser after this call — the full inventory, not a delta. May be empty. Whenever non-empty, exactly one entry carries `active: true`.

                  maxItems: 100

                  - `tab_id: string`

                    The caller-assigned identifier for this tab, unique within the inventory.

                    minLength: 1, maxLength: 4096, pattern: ^[^\x00-\x1f\x7f-\x9f\u2028\u2029]*$

                  - `title: string`

                    The title of the page the tab is showing. May be empty.

                    maxLength: 4096, pattern: ^[^\x00-\x1f\x7f-\x9f\u2028\u2029]*$

                  - `url: string`

                    The URL of the page the tab is showing. May be empty.

                    maxLength: 4096, pattern: ^[^\x00-\x1f\x7f-\x9f\u2028\u2029]*$

                  - `active: optional boolean`

                    Whether this tab is the active tab after this call. Whenever `tabs` is non-empty, exactly one entry is marked `active: true`.

                - `cache_control: optional BetaCacheControlEphemeral or null`

                  Create a cache control breakpoint at this content block.

                - `state_changes: optional array of BetaBrowserStateChange or null`

                  Tabs opened and download state changes during this call. "Nothing to report" is expressed by omitting the field, never by an empty list.

                  minItems: 1, maxItems: 200

                  - `BetaBrowserStateChangeTabOpened object`

                    A tab this call's execution opened that remains open at its end —
                    the creation delta of the `tabs` inventory, not an event log.

                    Carries only the `tab_id`; the tab's `title` and `url` live on its
                    `tabs` entry, which must include the same `tab_id`. A tab opened
                    during a failed call gets no deferred `tab_opened`; it simply appears
                    in the next result's `tabs` inventory.

                    - `type: "tab_opened"`

                    - `tab_id: string`

                      The `tab_id` of the opened tab, present in `tabs`.

                      minLength: 1, maxLength: 4096, pattern: ^[^\x00-\x1f\x7f-\x9f\u2028\u2029]*$

                  - `BetaBrowserStateChangeDownloadStarted object`

                    A file download that started during this call.

                    - `type: "download_started"`

                    - `download_id: string`

                      The caller-assigned identifier for this download, stable across the state changes reporting it.

                      minLength: 1, maxLength: 4096, pattern: ^[^\x00-\x1f\x7f-\x9f\u2028\u2029]*$

                    - `url: string`

                      The final post-redirect URL the download was served from.

                      maxLength: 4096, pattern: ^[^\x00-\x1f\x7f-\x9f\u2028\u2029]*$

                  - `BetaBrowserStateChangeDownloadCompleted object`

                    A file download that finished during this call, reported with the
                    same `download_id` as its `download_started` — or without a prior
                    `download_started`, when the download finished during the call that
                    started it (at most one state change per `download_id` per result).

                    - `type: "download_completed"`

                    - `download_id: string`

                      The caller-assigned identifier for this download, stable across the state changes reporting it.

                      minLength: 1, maxLength: 4096, pattern: ^[^\x00-\x1f\x7f-\x9f\u2028\u2029]*$

                    - `url: string`

                      The final post-redirect URL the download was served from.

                      maxLength: 4096, pattern: ^[^\x00-\x1f\x7f-\x9f\u2028\u2029]*$

                    - `path: optional string or null`

                      Where the executor saved the file, on the executor's filesystem. Only included when another tool in the same environment can read the file at that path.

                      maxLength: 4096, pattern: ^[^\x00-\x1f\x7f-\x9f\u2028\u2029]*$

                    - `size_bytes: optional number or null`

                      The completed download's size.

                      minimum: 0

                  - `BetaBrowserStateChangeDownloadFailed object`

                    A file download that failed — or was cancelled — during this call.

                    - `type: "download_failed"`

                    - `download_id: string`

                      The caller-assigned identifier for this download, stable across the state changes reporting it.

                      minLength: 1, maxLength: 4096, pattern: ^[^\x00-\x1f\x7f-\x9f\u2028\u2029]*$

                    - `url: string`

                      The final post-redirect URL the download was served from.

                      maxLength: 4096, pattern: ^[^\x00-\x1f\x7f-\x9f\u2028\u2029]*$

                    - `error: optional string or null`

                      The failure or cancellation detail, when known.

                      maxLength: 4096, pattern: ^[^\x00-\x1f\x7f-\x9f\u2028\u2029]*$

          - `is_error: optional boolean`

          - `status: optional "running" or "completed" or "failed"`

            The state of the tool call after this result. `running` keeps the call open, so that later `user` messages can send more results for it. `running` works only for a call to a custom tool that the request defines, and only when the model made that call directly, not from code execution. The request must then declare the `wait_20261101` tool. `completed` and `failed` end the call, and `failed` means the same as `is_error: true`. `status` and `is_error` cannot be sent together. Without `status`, the call ends as `failed` if `is_error` is true, and as `completed` otherwise.

            - `"running"`

            - `"completed"`

            - `"failed"`

          - `toolset_name: optional string or null`

            For a toolset member tool_result, the toolset family of the paired tool_use.

            minLength: 1, maxLength: 64, pattern: ^[a-zA-Z0-9_-]+$

        - `BetaServerToolUseBlockParam object`

          - `type: "server_tool_use"`

          - `id: string`

            pattern: ^srvtoolu_[a-zA-Z0-9_]+$

          - `input: map[unknown]`

          - `name: "advisor" or "web_search" or "web_fetch" or 5 more`

            - `"advisor"`

            - `"web_search"`

            - `"web_fetch"`

            - `"code_execution"`

            - `"bash_code_execution"`

            - `"text_editor_code_execution"`

            - `"tool_search_tool_regex"`

            - `"tool_search_tool_bm25"`

          - `cache_control: optional BetaCacheControlEphemeral or null`

            Create a cache control breakpoint at this content block.

          - `caller: optional BetaDirectCaller or BetaServerToolCaller or BetaServerToolCaller20260120`

            - `BetaDirectCaller object`

              Tool invocation directly from the model.

            - `BetaServerToolCaller object`

              Tool invocation generated by a server-side tool.

            - `BetaServerToolCaller20260120 object`

        - `BetaWebSearchToolResultBlockParam object`

          - `type: "web_search_tool_result"`

          - `content: BetaWebSearchToolResultBlockParamContent`

            - `ResultBlock = array of BetaWebSearchResultBlockParam`

              - `type: "web_search_result"`

              - `encrypted_content: string`

              - `title: string`

              - `url: string`

              - `page_age: optional string or null`

            - `BetaWebSearchToolRequestErrorObject object`

              - `type: "web_search_tool_result_error"`

              - `error_code: BetaWebSearchToolResultErrorCode`

                - `"invalid_tool_input"`

                - `"unavailable"`

                - `"max_uses_exceeded"`

                - `"too_many_requests"`

                - `"query_too_long"`

                - `"request_too_large"`

          - `tool_use_id: string`

            pattern: ^srvtoolu_[a-zA-Z0-9_]+$

          - `cache_control: optional BetaCacheControlEphemeral or null`

            Create a cache control breakpoint at this content block.

          - `caller: optional BetaDirectCaller or BetaServerToolCaller or BetaServerToolCaller20260120`

            - `BetaDirectCaller object`

              Tool invocation directly from the model.

            - `BetaServerToolCaller object`

              Tool invocation generated by a server-side tool.

            - `BetaServerToolCaller20260120 object`

        - `BetaWebFetchToolResultBlockParam object`

          - `type: "web_fetch_tool_result"`

          - `content: BetaWebFetchToolResultErrorBlockParam or BetaWebFetchBlockParam`

            - `BetaWebFetchToolResultErrorBlockParam object`

              - `type: "web_fetch_tool_result_error"`

              - `error_code: BetaWebFetchToolResultErrorCode`

                - `"invalid_tool_input"`

                - `"url_too_long"`

                - `"url_not_allowed"`

                - `"url_not_in_prior_context"`

                - `"url_not_accessible"`

                - `"unsupported_content_type"`

                - `"too_many_requests"`

                - `"max_uses_exceeded"`

                - `"unavailable"`

                - `"content_too_large"`

            - `BetaWebFetchBlockParam object`

              - `type: "web_fetch_result"`

              - `content: BetaRequestDocumentBlock`

              - `url: string`

                Fetched content URL

              - `retrieved_at: optional string or null`

                ISO 8601 timestamp when the content was retrieved

          - `tool_use_id: string`

            pattern: ^srvtoolu_[a-zA-Z0-9_]+$

          - `cache_control: optional BetaCacheControlEphemeral or null`

            Create a cache control breakpoint at this content block.

          - `caller: optional BetaDirectCaller or BetaServerToolCaller or BetaServerToolCaller20260120`

            - `BetaDirectCaller object`

              Tool invocation directly from the model.

            - `BetaServerToolCaller object`

              Tool invocation generated by a server-side tool.

            - `BetaServerToolCaller20260120 object`

        - `BetaAdvisorToolResultBlockParam object`

          - `type: "advisor_tool_result"`

          - `content: BetaAdvisorToolResultErrorParam or BetaAdvisorResultBlockParam or BetaAdvisorRedactedResultBlockParam`

            - `BetaAdvisorToolResultErrorParam object`

              - `type: "advisor_tool_result_error"`

              - `error_code: "max_uses_exceeded" or "prompt_too_long" or "too_many_requests" or 4 more`

                - `"max_uses_exceeded"`

                - `"prompt_too_long"`

                - `"too_many_requests"`

                - `"overloaded"`

                - `"unavailable"`

                - `"execution_time_exceeded"`

                - `"model_not_found"`

            - `BetaAdvisorResultBlockParam object`

              - `type: "advisor_result"`

              - `text: string`

              - `stop_reason: optional string or null`

            - `BetaAdvisorRedactedResultBlockParam object`

              - `type: "advisor_redacted_result"`

              - `encrypted_content: string`

                Opaque blob produced by a prior response; must be round-tripped verbatim.

              - `stop_reason: optional string or null`

          - `tool_use_id: string`

            pattern: ^srvtoolu_[a-zA-Z0-9_]+$

          - `cache_control: optional BetaCacheControlEphemeral or null`

            Create a cache control breakpoint at this content block.

        - `BetaCodeExecutionToolResultBlockParam object`

          - `type: "code_execution_tool_result"`

          - `content: BetaCodeExecutionToolResultBlockParamContent`

            - `BetaCodeExecutionToolResultErrorParam object`

              - `type: "code_execution_tool_result_error"`

              - `error_code: BetaCodeExecutionToolResultErrorCode`

                - `"invalid_tool_input"`

                - `"unavailable"`

                - `"too_many_requests"`

                - `"execution_time_exceeded"`

            - `BetaCodeExecutionResultBlockParam object`

              - `type: "code_execution_result"`

              - `content: array of BetaCodeExecutionOutputBlockParam`

                - `type: "code_execution_output"`

                - `file_id: string`

              - `return_code: number`

              - `stderr: string`

              - `stdout: string`

            - `BetaEncryptedCodeExecutionResultBlockParam object`

              The output and exit code of Python code that Claude ran with the code execution tool, with standard output in encrypted form, sent back in a later request.

              - `type: "encrypted_code_execution_result"`

              - `content: array of BetaCodeExecutionOutputBlockParam`

                - `type: "code_execution_output"`

                - `file_id: string`

              - `encrypted_stdout: string`

              - `return_code: number`

              - `stderr: string`

          - `tool_use_id: string`

            pattern: ^srvtoolu_[a-zA-Z0-9_]+$

          - `cache_control: optional BetaCacheControlEphemeral or null`

            Create a cache control breakpoint at this content block.

        - `BetaBashCodeExecutionToolResultBlockParam object`

          - `type: "bash_code_execution_tool_result"`

          - `content: BetaBashCodeExecutionToolResultErrorParam or BetaBashCodeExecutionResultBlockParam`

            - `BetaBashCodeExecutionToolResultErrorParam object`

              - `type: "bash_code_execution_tool_result_error"`

              - `error_code: "invalid_tool_input" or "unavailable" or "too_many_requests" or 2 more`

                - `"invalid_tool_input"`

                - `"unavailable"`

                - `"too_many_requests"`

                - `"execution_time_exceeded"`

                - `"output_file_too_large"`

            - `BetaBashCodeExecutionResultBlockParam object`

              - `type: "bash_code_execution_result"`

              - `content: array of BetaBashCodeExecutionOutputBlockParam`

                - `type: "bash_code_execution_output"`

                - `file_id: string`

              - `return_code: number`

              - `stderr: string`

              - `stdout: string`

          - `tool_use_id: string`

            pattern: ^srvtoolu_[a-zA-Z0-9_]+$

          - `cache_control: optional BetaCacheControlEphemeral or null`

            Create a cache control breakpoint at this content block.

        - `BetaTextEditorCodeExecutionToolResultBlockParam object`

          - `type: "text_editor_code_execution_tool_result"`

          - `content: BetaTextEditorCodeExecutionToolResultErrorParam or BetaTextEditorCodeExecutionViewResultBlockParam or BetaTextEditorCodeExecutionCreateResultBlockParam or BetaTextEditorCodeExecutionStrReplaceResultBlockParam`

            - `BetaTextEditorCodeExecutionToolResultErrorParam object`

              - `type: "text_editor_code_execution_tool_result_error"`

              - `error_code: "invalid_tool_input" or "unavailable" or "too_many_requests" or 2 more`

                - `"invalid_tool_input"`

                - `"unavailable"`

                - `"too_many_requests"`

                - `"execution_time_exceeded"`

                - `"file_not_found"`

              - `error_message: optional string or null`

            - `BetaTextEditorCodeExecutionViewResultBlockParam object`

              - `type: "text_editor_code_execution_view_result"`

              - `content: string`

              - `file_type: "text" or "image" or "pdf"`

                - `"text"`

                - `"image"`

                - `"pdf"`

              - `num_lines: optional number or null`

              - `start_line: optional number or null`

              - `total_lines: optional number or null`

            - `BetaTextEditorCodeExecutionCreateResultBlockParam object`

              - `type: "text_editor_code_execution_create_result"`

              - `is_file_update: boolean`

            - `BetaTextEditorCodeExecutionStrReplaceResultBlockParam object`

              - `type: "text_editor_code_execution_str_replace_result"`

              - `lines: optional array of string or null`

              - `new_lines: optional number or null`

              - `new_start: optional number or null`

              - `old_lines: optional number or null`

              - `old_start: optional number or null`

          - `tool_use_id: string`

            pattern: ^srvtoolu_[a-zA-Z0-9_]+$

          - `cache_control: optional BetaCacheControlEphemeral or null`

            Create a cache control breakpoint at this content block.

        - `BetaToolSearchToolResultBlockParam object`

          - `type: "tool_search_tool_result"`

          - `content: BetaToolSearchToolResultErrorParam or BetaToolSearchToolSearchResultBlockParam`

            - `BetaToolSearchToolResultErrorParam object`

              - `type: "tool_search_tool_result_error"`

              - `error_code: "invalid_tool_input" or "unavailable" or "too_many_requests" or "execution_time_exceeded"`

                - `"invalid_tool_input"`

                - `"unavailable"`

                - `"too_many_requests"`

                - `"execution_time_exceeded"`

              - `error_message: optional string or null`

            - `BetaToolSearchToolSearchResultBlockParam object`

              - `type: "tool_search_tool_search_result"`

              - `tool_references: array of BetaToolReferenceBlockParam`

                - `type: "tool_reference"`

                - `tool_name: string`

                  minLength: 1, maxLength: 256, pattern: ^[a-zA-Z0-9_-]{1,256}$

                - `cache_control: optional BetaCacheControlEphemeral or null`

                  Create a cache control breakpoint at this content block.

          - `tool_use_id: string`

            pattern: ^srvtoolu_[a-zA-Z0-9_]+$

          - `cache_control: optional BetaCacheControlEphemeral or null`

            Create a cache control breakpoint at this content block.

        - `BetaMCPToolUseBlockParam object`

          - `type: "mcp_tool_use"`

          - `id: string`

            pattern: ^[a-zA-Z0-9_-]+$

          - `input: map[unknown]`

          - `name: string`

          - `server_name: string`

            The name of the MCP server

          - `cache_control: optional BetaCacheControlEphemeral or null`

            Create a cache control breakpoint at this content block.

        - `BetaRequestMCPToolResultBlockParam object`

          - `type: "mcp_tool_result"`

          - `tool_use_id: string`

            pattern: ^[a-zA-Z0-9_-]+$

          - `cache_control: optional BetaCacheControlEphemeral or null`

            Create a cache control breakpoint at this content block.

          - `content: optional string or array of BetaMCPToolResultContentParam`

            - `string`

            - `BetaMCPToolResultBlockParamContent = array of BetaMCPToolResultContentParam`

              - `BetaTextBlockParam object`

              - `BetaMCPToolResultImageBlockParam object`

                An image from an MCP tool's result, sent back from an earlier response.

                - `type: "image"`

                - `source: BetaBase64ImageSource`

                  The image's media type and base64 data.

                  - `BetaBase64ImageSource object`

                - `transformations: optional BetaImageTransformationsParam or null`

                  Configures the transformations the server applies to this image before the model observes it.

          - `is_error: optional boolean`

        - `BetaContainerUploadBlockParam object`

          A content block that represents a file to be uploaded to the container
          Files uploaded via this block will be available in the container's input directory.

          - `type: "container_upload"`

          - `file_id: string`

          - `cache_control: optional BetaCacheControlEphemeral or null`

            Create a cache control breakpoint at this content block.

        - `BetaCompactionBlockParam object`

          A compaction block containing summary of previous context.

          Users should round-trip these blocks from responses to subsequent requests
          to maintain context across compaction boundaries.

          When content is None, the block represents a failed compaction. The server
          treats these as no-ops. Empty string content is not allowed.

          - `type: "compaction"`

          - `cache_control: optional BetaCacheControlEphemeral or null`

            Create a cache control breakpoint at this content block.

          - `content: optional string or null`

            Summary of previously compacted content, or null if compaction failed

          - `encrypted_content: optional string or null`

            Opaque metadata from prior compaction, to be round-tripped verbatim

          - `signature: optional string or null`

            The block's signature as returned, to be sent back verbatim

          - `tool_changes: optional array of BetaRequestToolAdditionBlock or BetaRequestToolRemovalBlock or null`

            The tool changes of the compacted range, as the server returned them on this block: the `tool_addition` and `tool_removal` entries that take the request's `tools` to the tool set in effect at the end of the range. Send them back unchanged with the block.

            - `BetaRequestToolAdditionBlock object`

              Mid-conversation directive to make a tool available.

              `tool` is a reference to a tool (or MCP toolset) declared in the
              request's `tools`. Under the `inline-tools-2026-09-15` beta it may
              instead be a reference to a tool defined earlier in `messages`, or a
              `tool_definition` object that carries an inline tool definition in
              `definition` (the same object a `tools` entry holds). An `mcp_toolset`
              definition also requires `mcp-client-2026-09-15` or a later MCP beta. The tool is
              offered to the model from this point in the conversation onward.

              - `type: "tool_addition"`

              - `tool: BetaToolChangeToolReference or BetaToolChangeMCPToolReference or BetaToolChangeMCPToolsetReference or BetaToolChangeToolDefinitionParam`

                - `BetaToolChangeToolReference object`

                  Reference to a single tool, by the name the model uses to call it: a
                  tool declared in `tools` or defined by an earlier `tool_addition`
                  block. Does not accept the composed `{server}_{name}` form the server
                  assigns to MCP-resolved tools; use `mcp_tool_reference` or
                  `mcp_toolset_reference` for those.

                  - `type: "tool_reference"`

                  - `name: string`

                    pattern: ^[a-zA-Z0-9_-]{1,128}$

                - `BetaToolChangeMCPToolReference object`

                  Reference to a single MCP tool by its server and remote name; the
                  same `server_name`/`name` pair `mcp_tool_use` carries.

                  - `type: "mcp_tool_reference"`

                  - `name: string`

                  - `server_name: string`

                - `BetaToolChangeMCPToolsetReference object`

                  Reference to every tool in the named MCP server's toolset.

                  - `type: "mcp_toolset_reference"`

                  - `server_name: string`

                - `BetaToolChangeToolDefinitionParam object`

                  A tool defined by value: `definition` is a `tools` entry (any kind
                  `tools` accepts, an MCP toolset included). An `mcp_toolset` given here
                  also requires `mcp-client-2026-09-15` or a later MCP beta.

                  - `type: "tool_definition"`

                  - `definition: BetaToolUnion`

                    - `BetaTool object`

                      - `type: optional "custom" or null`

                      - `input_schema: object`

                        [JSON schema](https://json-schema.org/draft/2020-12) for this tool's input.

                        This defines the shape of the `input` that your tool accepts and that the model will produce.

                        - `type: "object"`

                        - `properties: optional map[unknown] or null`

                        - `required: optional array of string or null`

                      - `name: string`

                        Name of the tool.

                        This is how the tool will be called by the model and in `tool_use` blocks.

                        minLength: 1, maxLength: 128, pattern: ^[a-zA-Z0-9_-]{1,128}$

                      - `allowed_callers: optional array of "direct" or "code_execution_20250825" or "code_execution_20260120" or "code_execution_20260521"`

                        - `"direct"`

                        - `"code_execution_20250825"`

                        - `"code_execution_20260120"`

                        - `"code_execution_20260521"`

                      - `cache_control: optional BetaCacheControlEphemeral or null`

                        Create a cache control breakpoint at this content block.

                      - `defer_loading: optional boolean`

                        If true, tool will not be included in initial system prompt. Only loaded when returned via tool_reference from tool search.

                      - `description: optional string`

                        Description of what this tool does.

                        Tool descriptions should be as detailed as possible. The more information that the model has about what the tool is and how to use it, the better it will perform. You can use natural language descriptions to reinforce important aspects of the tool input JSON schema.

                      - `eager_input_streaming: optional boolean or null`

                        Enable eager input streaming for this tool. When true, tool input parameters will be streamed incrementally as they are generated, and types will be inferred on-the-fly rather than buffering the full JSON output. When false, streaming is disabled for this tool even if the fine-grained-tool-streaming beta is active. When null (default), uses the default behavior based on beta headers.

                      - `input_examples: optional array of map[unknown]`

                      - `strict: optional boolean`

                        When true, guarantees schema validation on tool names and inputs

                    - `BetaToolBash20241022 object`

                      - `type: "bash_20241022"`

                      - `name: "bash"`

                        Name of the tool.

                        This is how the tool will be called by the model and in `tool_use` blocks.

                      - `allowed_callers: optional array of "direct" or "code_execution_20250825" or "code_execution_20260120" or "code_execution_20260521"`

                        - `"direct"`

                        - `"code_execution_20250825"`

                        - `"code_execution_20260120"`

                        - `"code_execution_20260521"`

                      - `cache_control: optional BetaCacheControlEphemeral or null`

                        Create a cache control breakpoint at this content block.

                      - `defer_loading: optional boolean`

                        If true, tool will not be included in initial system prompt. Only loaded when returned via tool_reference from tool search.

                      - `input_examples: optional array of map[unknown]`

                      - `strict: optional boolean`

                        When true, guarantees schema validation on tool names and inputs

                    - `BetaToolBash20250124 object`

                      - `type: "bash_20250124"`

                      - `name: "bash"`

                        Name of the tool.

                        This is how the tool will be called by the model and in `tool_use` blocks.

                      - `allowed_callers: optional array of "direct" or "code_execution_20250825" or "code_execution_20260120" or "code_execution_20260521"`

                        - `"direct"`

                        - `"code_execution_20250825"`

                        - `"code_execution_20260120"`

                        - `"code_execution_20260521"`

                      - `cache_control: optional BetaCacheControlEphemeral or null`

                        Create a cache control breakpoint at this content block.

                      - `defer_loading: optional boolean`

                        If true, tool will not be included in initial system prompt. Only loaded when returned via tool_reference from tool search.

                      - `input_examples: optional array of map[unknown]`

                      - `strict: optional boolean`

                        When true, guarantees schema validation on tool names and inputs

                    - `BetaCodeExecutionTool20250522 object`

                      - `type: "code_execution_20250522"`

                      - `name: "code_execution"`

                        Name of the tool.

                        This is how the tool will be called by the model and in `tool_use` blocks.

                      - `allowed_callers: optional array of "direct" or "code_execution_20250825" or "code_execution_20260120" or "code_execution_20260521"`

                        - `"direct"`

                        - `"code_execution_20250825"`

                        - `"code_execution_20260120"`

                        - `"code_execution_20260521"`

                      - `cache_control: optional BetaCacheControlEphemeral or null`

                        Create a cache control breakpoint at this content block.

                      - `defer_loading: optional boolean`

                        If true, tool will not be included in initial system prompt. Only loaded when returned via tool_reference from tool search.

                      - `strict: optional boolean`

                        When true, guarantees schema validation on tool names and inputs

                    - `BetaCodeExecutionTool20250825 object`

                      - `type: "code_execution_20250825"`

                      - `name: "code_execution"`

                        Name of the tool.

                        This is how the tool will be called by the model and in `tool_use` blocks.

                      - `allowed_callers: optional array of "direct" or "code_execution_20250825" or "code_execution_20260120" or "code_execution_20260521"`

                        - `"direct"`

                        - `"code_execution_20250825"`

                        - `"code_execution_20260120"`

                        - `"code_execution_20260521"`

                      - `cache_control: optional BetaCacheControlEphemeral or null`

                        Create a cache control breakpoint at this content block.

                      - `defer_loading: optional boolean`

                        If true, tool will not be included in initial system prompt. Only loaded when returned via tool_reference from tool search.

                      - `strict: optional boolean`

                        When true, guarantees schema validation on tool names and inputs

                    - `BetaCodeExecutionTool20260120 object`

                      A `tools` entry for the code execution tool, version `code_execution_20260120`. It adds REPL state persistence to version `code_execution_20250825`.

                      REPL state persistence applies with programmatic tool calling. With it, the Python interpreter state, such as variable bindings, persists across requests that reuse the container.

                      See the [code execution tool guide](https://platform.claude.com/docs/en/agents-and-tools/tool-use/code-execution-tool?sdk=http#tool-versions) to learn what each tool version adds.

                      - `type: "code_execution_20260120"`

                      - `name: "code_execution"`

                        Name of the tool.

                        This is how the tool will be called by the model and in `tool_use` blocks.

                      - `allowed_callers: optional array of "direct" or "code_execution_20250825" or "code_execution_20260120" or "code_execution_20260521"`

                        - `"direct"`

                        - `"code_execution_20250825"`

                        - `"code_execution_20260120"`

                        - `"code_execution_20260521"`

                      - `cache_control: optional BetaCacheControlEphemeral or null`

                        Create a cache control breakpoint at this content block.

                      - `defer_loading: optional boolean`

                        If true, tool will not be included in initial system prompt. Only loaded when returned via tool_reference from tool search.

                      - `strict: optional boolean`

                        When true, guarantees schema validation on tool names and inputs

                    - `BetaCodeExecutionTool20260521 object`

                      Code execution tool with REPL state persistence.

                      - `type: "code_execution_20260521"`

                      - `name: "code_execution"`

                        Name of the tool.

                        This is how the tool will be called by the model and in `tool_use` blocks.

                      - `allowed_callers: optional array of "direct" or "code_execution_20250825" or "code_execution_20260120" or "code_execution_20260521"`

                        - `"direct"`

                        - `"code_execution_20250825"`

                        - `"code_execution_20260120"`

                        - `"code_execution_20260521"`

                      - `cache_control: optional BetaCacheControlEphemeral or null`

                        Create a cache control breakpoint at this content block.

                      - `defer_loading: optional boolean`

                        If true, tool will not be included in initial system prompt. Only loaded when returned via tool_reference from tool search.

                      - `strict: optional boolean`

                        When true, guarantees schema validation on tool names and inputs

                    - `BetaBrowserToolset20260801 object`

                      The browser toolset: a single `tools[]` entry (carrying no
                      `name`) that declares the browser tool family. The model is served
                      the family's tool with any members disabled via `configs` removed
                      from its schema.

                      - `type: "browser_toolset_20260801"`

                      - `cache_control: optional BetaCacheControlEphemeral or null`

                        Create a cache control breakpoint at this content block.

                      - `configs: optional BetaBrowserToolsetConfigs or null`

                        Sparse per-member overrides, keyed by member name. Absent, null, and {} are equivalent; a member's defaults apply wherever its key is absent.

                        - `type: optional BetaBrowserTypeConfig or null`

                          `type`'s config overrides.

                          - `defer_loading: optional boolean or null`

                            Defer loading for this member. Must resolve to the same value on every enabled member of the toolset.

                          - `enabled: optional boolean or null`

                            Whether this member is offered to the model. Default is per member, per the toolset's documentation. A member whose enabled resolves false is withheld from the served schema.

                        - `close_tab: optional BetaBrowserCloseTabConfig or null`

                          `close_tab`'s config overrides.

                          - `defer_loading: optional boolean or null`

                            Defer loading for this member. Must resolve to the same value on every enabled member of the toolset.

                          - `enabled: optional boolean or null`

                            Whether this member is offered to the model. Default is per member, per the toolset's documentation. A member whose enabled resolves false is withheld from the served schema.

                        - `double_click: optional BetaBrowserDoubleClickConfig or null`

                          `double_click`'s config overrides.

                          - `defer_loading: optional boolean or null`

                            Defer loading for this member. Must resolve to the same value on every enabled member of the toolset.

                          - `enabled: optional boolean or null`

                            Whether this member is offered to the model. Default is per member, per the toolset's documentation. A member whose enabled resolves false is withheld from the served schema.

                        - `file_upload: optional BetaBrowserFileUploadConfig or null`

                          `file_upload`'s config overrides.

                          - `defer_loading: optional boolean or null`

                            Defer loading for this member. Must resolve to the same value on every enabled member of the toolset.

                          - `enabled: optional boolean or null`

                            Whether this member is offered to the model. Default is per member, per the toolset's documentation. A member whose enabled resolves false is withheld from the served schema.

                        - `find: optional BetaBrowserFindConfig or null`

                          `find`'s config overrides.

                          - `defer_loading: optional boolean or null`

                            Defer loading for this member. Must resolve to the same value on every enabled member of the toolset.

                          - `enabled: optional boolean or null`

                            Whether this member is offered to the model. Default is per member, per the toolset's documentation. A member whose enabled resolves false is withheld from the served schema.

                        - `form_input: optional BetaBrowserFormInputConfig or null`

                          `form_input`'s config overrides.

                          - `defer_loading: optional boolean or null`

                            Defer loading for this member. Must resolve to the same value on every enabled member of the toolset.

                          - `enabled: optional boolean or null`

                            Whether this member is offered to the model. Default is per member, per the toolset's documentation. A member whose enabled resolves false is withheld from the served schema.

                        - `get_page_text: optional BetaBrowserGetPageTextConfig or null`

                          `get_page_text`'s config overrides.

                          - `defer_loading: optional boolean or null`

                            Defer loading for this member. Must resolve to the same value on every enabled member of the toolset.

                          - `enabled: optional boolean or null`

                            Whether this member is offered to the model. Default is per member, per the toolset's documentation. A member whose enabled resolves false is withheld from the served schema.

                        - `hold_key: optional BetaBrowserHoldKeyConfig or null`

                          `hold_key`'s config overrides.

                          - `defer_loading: optional boolean or null`

                            Defer loading for this member. Must resolve to the same value on every enabled member of the toolset.

                          - `enabled: optional boolean or null`

                            Whether this member is offered to the model. Default is per member, per the toolset's documentation. A member whose enabled resolves false is withheld from the served schema.

                        - `hover: optional BetaBrowserHoverConfig or null`

                          `hover`'s config overrides.

                          - `defer_loading: optional boolean or null`

                            Defer loading for this member. Must resolve to the same value on every enabled member of the toolset.

                          - `enabled: optional boolean or null`

                            Whether this member is offered to the model. Default is per member, per the toolset's documentation. A member whose enabled resolves false is withheld from the served schema.

                        - `javascript_exec: optional BetaBrowserJavaScriptExecConfig or null`

                          `javascript_exec`'s config overrides.

                          - `defer_loading: optional boolean or null`

                            Defer loading for this member. Must resolve to the same value on every enabled member of the toolset.

                          - `enabled: optional boolean or null`

                            Whether this member is offered to the model. Default is per member, per the toolset's documentation. A member whose enabled resolves false is withheld from the served schema.

                        - `key: optional BetaBrowserKeyConfig or null`

                          `key`'s config overrides.

                          - `defer_loading: optional boolean or null`

                            Defer loading for this member. Must resolve to the same value on every enabled member of the toolset.

                          - `enabled: optional boolean or null`

                            Whether this member is offered to the model. Default is per member, per the toolset's documentation. A member whose enabled resolves false is withheld from the served schema.

                        - `left_click: optional BetaBrowserLeftClickConfig or null`

                          `left_click`'s config overrides.

                          - `defer_loading: optional boolean or null`

                            Defer loading for this member. Must resolve to the same value on every enabled member of the toolset.

                          - `enabled: optional boolean or null`

                            Whether this member is offered to the model. Default is per member, per the toolset's documentation. A member whose enabled resolves false is withheld from the served schema.

                        - `left_click_drag: optional BetaBrowserLeftClickDragConfig or null`

                          `left_click_drag`'s config overrides.

                          - `defer_loading: optional boolean or null`

                            Defer loading for this member. Must resolve to the same value on every enabled member of the toolset.

                          - `enabled: optional boolean or null`

                            Whether this member is offered to the model. Default is per member, per the toolset's documentation. A member whose enabled resolves false is withheld from the served schema.

                        - `left_mouse_down: optional BetaBrowserLeftMouseDownConfig or null`

                          `left_mouse_down`'s config overrides.

                          - `defer_loading: optional boolean or null`

                            Defer loading for this member. Must resolve to the same value on every enabled member of the toolset.

                          - `enabled: optional boolean or null`

                            Whether this member is offered to the model. Default is per member, per the toolset's documentation. A member whose enabled resolves false is withheld from the served schema.

                        - `left_mouse_up: optional BetaBrowserLeftMouseUpConfig or null`

                          `left_mouse_up`'s config overrides.

                          - `defer_loading: optional boolean or null`

                            Defer loading for this member. Must resolve to the same value on every enabled member of the toolset.

                          - `enabled: optional boolean or null`

                            Whether this member is offered to the model. Default is per member, per the toolset's documentation. A member whose enabled resolves false is withheld from the served schema.

                        - `list_tabs: optional BetaBrowserListTabsConfig or null`

                          `list_tabs`'s config overrides.

                          - `defer_loading: optional boolean or null`

                            Defer loading for this member. Must resolve to the same value on every enabled member of the toolset.

                          - `enabled: optional boolean or null`

                            Whether this member is offered to the model. Default is per member, per the toolset's documentation. A member whose enabled resolves false is withheld from the served schema.

                        - `middle_click: optional BetaBrowserMiddleClickConfig or null`

                          `middle_click`'s config overrides.

                          - `defer_loading: optional boolean or null`

                            Defer loading for this member. Must resolve to the same value on every enabled member of the toolset.

                          - `enabled: optional boolean or null`

                            Whether this member is offered to the model. Default is per member, per the toolset's documentation. A member whose enabled resolves false is withheld from the served schema.

                        - `mouse_move: optional BetaBrowserMouseMoveConfig or null`

                          `mouse_move`'s config overrides.

                          - `defer_loading: optional boolean or null`

                            Defer loading for this member. Must resolve to the same value on every enabled member of the toolset.

                          - `enabled: optional boolean or null`

                            Whether this member is offered to the model. Default is per member, per the toolset's documentation. A member whose enabled resolves false is withheld from the served schema.

                        - `navigate: optional BetaBrowserNavigateConfig or null`

                          `navigate`'s config overrides.

                          - `defer_loading: optional boolean or null`

                            Defer loading for this member. Must resolve to the same value on every enabled member of the toolset.

                          - `enabled: optional boolean or null`

                            Whether this member is offered to the model. Default is per member, per the toolset's documentation. A member whose enabled resolves false is withheld from the served schema.

                        - `new_tab: optional BetaBrowserNewTabConfig or null`

                          `new_tab`'s config overrides.

                          - `defer_loading: optional boolean or null`

                            Defer loading for this member. Must resolve to the same value on every enabled member of the toolset.

                          - `enabled: optional boolean or null`

                            Whether this member is offered to the model. Default is per member, per the toolset's documentation. A member whose enabled resolves false is withheld from the served schema.

                        - `read_console: optional BetaBrowserReadConsoleConfig or null`

                          `read_console`'s config overrides.

                          - `defer_loading: optional boolean or null`

                            Defer loading for this member. Must resolve to the same value on every enabled member of the toolset.

                          - `enabled: optional boolean or null`

                            Whether this member is offered to the model. Default is per member, per the toolset's documentation. A member whose enabled resolves false is withheld from the served schema.

                        - `read_network: optional BetaBrowserReadNetworkConfig or null`

                          `read_network`'s config overrides.

                          - `defer_loading: optional boolean or null`

                            Defer loading for this member. Must resolve to the same value on every enabled member of the toolset.

                          - `enabled: optional boolean or null`

                            Whether this member is offered to the model. Default is per member, per the toolset's documentation. A member whose enabled resolves false is withheld from the served schema.

                        - `read_page: optional BetaBrowserReadPageConfig or null`

                          `read_page`'s config overrides.

                          - `defer_loading: optional boolean or null`

                            Defer loading for this member. Must resolve to the same value on every enabled member of the toolset.

                          - `enabled: optional boolean or null`

                            Whether this member is offered to the model. Default is per member, per the toolset's documentation. A member whose enabled resolves false is withheld from the served schema.

                        - `right_click: optional BetaBrowserRightClickConfig or null`

                          `right_click`'s config overrides.

                          - `defer_loading: optional boolean or null`

                            Defer loading for this member. Must resolve to the same value on every enabled member of the toolset.

                          - `enabled: optional boolean or null`

                            Whether this member is offered to the model. Default is per member, per the toolset's documentation. A member whose enabled resolves false is withheld from the served schema.

                        - `screenshot: optional BetaBrowserScreenshotConfig or null`

                          `screenshot`'s config overrides.

                          - `defer_loading: optional boolean or null`

                            Defer loading for this member. Must resolve to the same value on every enabled member of the toolset.

                          - `enabled: optional boolean or null`

                            Whether this member is offered to the model. Default is per member, per the toolset's documentation. A member whose enabled resolves false is withheld from the served schema.

                        - `scroll: optional BetaBrowserScrollConfig or null`

                          `scroll`'s config overrides.

                          - `defer_loading: optional boolean or null`

                            Defer loading for this member. Must resolve to the same value on every enabled member of the toolset.

                          - `enabled: optional boolean or null`

                            Whether this member is offered to the model. Default is per member, per the toolset's documentation. A member whose enabled resolves false is withheld from the served schema.

                        - `scroll_to: optional BetaBrowserScrollToConfig or null`

                          `scroll_to`'s config overrides.

                          - `defer_loading: optional boolean or null`

                            Defer loading for this member. Must resolve to the same value on every enabled member of the toolset.

                          - `enabled: optional boolean or null`

                            Whether this member is offered to the model. Default is per member, per the toolset's documentation. A member whose enabled resolves false is withheld from the served schema.

                        - `switch_tab: optional BetaBrowserSwitchTabConfig or null`

                          `switch_tab`'s config overrides.

                          - `defer_loading: optional boolean or null`

                            Defer loading for this member. Must resolve to the same value on every enabled member of the toolset.

                          - `enabled: optional boolean or null`

                            Whether this member is offered to the model. Default is per member, per the toolset's documentation. A member whose enabled resolves false is withheld from the served schema.

                        - `triple_click: optional BetaBrowserTripleClickConfig or null`

                          `triple_click`'s config overrides.

                          - `defer_loading: optional boolean or null`

                            Defer loading for this member. Must resolve to the same value on every enabled member of the toolset.

                          - `enabled: optional boolean or null`

                            Whether this member is offered to the model. Default is per member, per the toolset's documentation. A member whose enabled resolves false is withheld from the served schema.

                        - `wait: optional BetaBrowserWaitConfig or null`

                          `wait`'s config overrides.

                          - `defer_loading: optional boolean or null`

                            Defer loading for this member. Must resolve to the same value on every enabled member of the toolset.

                          - `enabled: optional boolean or null`

                            Whether this member is offered to the model. Default is per member, per the toolset's documentation. A member whose enabled resolves false is withheld from the served schema.

                        - `zoom: optional BetaBrowserZoomConfig or null`

                          `zoom`'s config overrides.

                          - `defer_loading: optional boolean or null`

                            Defer loading for this member. Must resolve to the same value on every enabled member of the toolset.

                          - `enabled: optional boolean or null`

                            Whether this member is offered to the model. Default is per member, per the toolset's documentation. A member whose enabled resolves false is withheld from the served schema.

                    - `BetaToolComputerUse20241022 object`

                      - `type: "computer_20241022"`

                      - `display_height_px: number`

                        The height of the display in pixels.

                        minimum: 1

                      - `display_width_px: number`

                        The width of the display in pixels.

                        minimum: 1

                      - `name: "computer"`

                        Name of the tool.

                        This is how the tool will be called by the model and in `tool_use` blocks.

                      - `allowed_callers: optional array of "direct" or "code_execution_20250825" or "code_execution_20260120" or "code_execution_20260521"`

                        - `"direct"`

                        - `"code_execution_20250825"`

                        - `"code_execution_20260120"`

                        - `"code_execution_20260521"`

                      - `cache_control: optional BetaCacheControlEphemeral or null`

                        Create a cache control breakpoint at this content block.

                      - `defer_loading: optional boolean`

                        If true, tool will not be included in initial system prompt. Only loaded when returned via tool_reference from tool search.

                      - `display_number: optional number or null`

                        The X11 display number (e.g. 0, 1) for the display.

                        minimum: 0

                      - `input_examples: optional array of map[unknown]`

                      - `strict: optional boolean`

                        When true, guarantees schema validation on tool names and inputs

                    - `BetaMemoryTool20250818 object`

                      - `type: "memory_20250818"`

                      - `name: "memory"`

                        Name of the tool.

                        This is how the tool will be called by the model and in `tool_use` blocks.

                      - `allowed_callers: optional array of "direct" or "code_execution_20250825" or "code_execution_20260120" or "code_execution_20260521"`

                        - `"direct"`

                        - `"code_execution_20250825"`

                        - `"code_execution_20260120"`

                        - `"code_execution_20260521"`

                      - `cache_control: optional BetaCacheControlEphemeral or null`

                        Create a cache control breakpoint at this content block.

                      - `defer_loading: optional boolean`

                        If true, tool will not be included in initial system prompt. Only loaded when returned via tool_reference from tool search.

                      - `input_examples: optional array of map[unknown]`

                      - `strict: optional boolean`

                        When true, guarantees schema validation on tool names and inputs

                    - `BetaToolComputerUse20250124 object`

                      - `type: "computer_20250124"`

                      - `display_height_px: number`

                        The height of the display in pixels.

                        minimum: 1

                      - `display_width_px: number`

                        The width of the display in pixels.

                        minimum: 1

                      - `name: "computer"`

                        Name of the tool.

                        This is how the tool will be called by the model and in `tool_use` blocks.

                      - `allowed_callers: optional array of "direct" or "code_execution_20250825" or "code_execution_20260120" or "code_execution_20260521"`

                        - `"direct"`

                        - `"code_execution_20250825"`

                        - `"code_execution_20260120"`

                        - `"code_execution_20260521"`

                      - `cache_control: optional BetaCacheControlEphemeral or null`

                        Create a cache control breakpoint at this content block.

                      - `defer_loading: optional boolean`

                        If true, tool will not be included in initial system prompt. Only loaded when returned via tool_reference from tool search.

                      - `display_number: optional number or null`

                        The X11 display number (e.g. 0, 1) for the display.

                        minimum: 0

                      - `input_examples: optional array of map[unknown]`

                      - `strict: optional boolean`

                        When true, guarantees schema validation on tool names and inputs

                    - `BetaToolTextEditor20241022 object`

                      - `type: "text_editor_20241022"`

                      - `name: "str_replace_editor"`

                        Name of the tool.

                        This is how the tool will be called by the model and in `tool_use` blocks.

                      - `allowed_callers: optional array of "direct" or "code_execution_20250825" or "code_execution_20260120" or "code_execution_20260521"`

                        - `"direct"`

                        - `"code_execution_20250825"`

                        - `"code_execution_20260120"`

                        - `"code_execution_20260521"`

                      - `cache_control: optional BetaCacheControlEphemeral or null`

                        Create a cache control breakpoint at this content block.

                      - `defer_loading: optional boolean`

                        If true, tool will not be included in initial system prompt. Only loaded when returned via tool_reference from tool search.

                      - `input_examples: optional array of map[unknown]`

                      - `strict: optional boolean`

                        When true, guarantees schema validation on tool names and inputs

                    - `BetaToolComputerUse20251124 object`

                      - `type: "computer_20251124"`

                      - `display_height_px: number`

                        The height of the display in pixels.

                        minimum: 1

                      - `display_width_px: number`

                        The width of the display in pixels.

                        minimum: 1

                      - `name: "computer"`

                        Name of the tool.

                        This is how the tool will be called by the model and in `tool_use` blocks.

                      - `allowed_callers: optional array of "direct" or "code_execution_20250825" or "code_execution_20260120" or "code_execution_20260521"`

                        - `"direct"`

                        - `"code_execution_20250825"`

                        - `"code_execution_20260120"`

                        - `"code_execution_20260521"`

                      - `cache_control: optional BetaCacheControlEphemeral or null`

                        Create a cache control breakpoint at this content block.

                      - `defer_loading: optional boolean`

                        If true, tool will not be included in initial system prompt. Only loaded when returned via tool_reference from tool search.

                      - `display_number: optional number or null`

                        The X11 display number (e.g. 0, 1) for the display.

                        minimum: 0

                      - `enable_zoom: optional boolean`

                        Whether to enable an action to take a zoomed-in screenshot of the screen.

                      - `input_examples: optional array of map[unknown]`

                      - `strict: optional boolean`

                        When true, guarantees schema validation on tool names and inputs

                    - `BetaComputerToolset20260801 object`

                      The computer toolset: a single `tools[]` entry (carrying no
                      `name`) that declares the computer tool family. The model is
                      served the family's tool with any members disabled via `configs`
                      removed from its schema. Every member is enabled by default, zoom
                      included. The single-tool options `display_number` and
                      `enable_zoom` are not fields of a toolset entry — it carries only
                      `type`, `configs`, and `cache_control`; zoom is controlled
                      via `configs.zoom.enabled`.

                      - `type: "computer_toolset_20260801"`

                      - `cache_control: optional BetaCacheControlEphemeral or null`

                        Create a cache control breakpoint at this content block.

                      - `configs: optional BetaComputerToolsetConfigs or null`

                        Sparse per-member overrides, keyed by member name. Absent, null, and {} are equivalent; a member's defaults apply wherever its key is absent.

                        - `type: optional BetaComputerTypeConfig or null`

                          `type`'s config overrides.

                          - `defer_loading: optional boolean or null`

                            Defer loading for this member. Must resolve to the same value on every enabled member of the toolset.

                          - `enabled: optional boolean or null`

                            Whether this member is offered to the model. Default is per member, per the toolset's documentation. A member whose enabled resolves false is withheld from the served schema.

                        - `cursor_position: optional BetaComputerCursorPositionConfig or null`

                          `cursor_position`'s config overrides.

                          - `defer_loading: optional boolean or null`

                            Defer loading for this member. Must resolve to the same value on every enabled member of the toolset.

                          - `enabled: optional boolean or null`

                            Whether this member is offered to the model. Default is per member, per the toolset's documentation. A member whose enabled resolves false is withheld from the served schema.

                        - `double_click: optional BetaComputerDoubleClickConfig or null`

                          `double_click`'s config overrides.

                          - `defer_loading: optional boolean or null`

                            Defer loading for this member. Must resolve to the same value on every enabled member of the toolset.

                          - `enabled: optional boolean or null`

                            Whether this member is offered to the model. Default is per member, per the toolset's documentation. A member whose enabled resolves false is withheld from the served schema.

                        - `hold_key: optional BetaComputerHoldKeyConfig or null`

                          `hold_key`'s config overrides.

                          - `defer_loading: optional boolean or null`

                            Defer loading for this member. Must resolve to the same value on every enabled member of the toolset.

                          - `enabled: optional boolean or null`

                            Whether this member is offered to the model. Default is per member, per the toolset's documentation. A member whose enabled resolves false is withheld from the served schema.

                        - `key: optional BetaComputerKeyConfig or null`

                          `key`'s config overrides.

                          - `defer_loading: optional boolean or null`

                            Defer loading for this member. Must resolve to the same value on every enabled member of the toolset.

                          - `enabled: optional boolean or null`

                            Whether this member is offered to the model. Default is per member, per the toolset's documentation. A member whose enabled resolves false is withheld from the served schema.

                        - `left_click: optional BetaComputerLeftClickConfig or null`

                          `left_click`'s config overrides.

                          - `defer_loading: optional boolean or null`

                            Defer loading for this member. Must resolve to the same value on every enabled member of the toolset.

                          - `enabled: optional boolean or null`

                            Whether this member is offered to the model. Default is per member, per the toolset's documentation. A member whose enabled resolves false is withheld from the served schema.

                        - `left_click_drag: optional BetaComputerLeftClickDragConfig or null`

                          `left_click_drag`'s config overrides.

                          - `defer_loading: optional boolean or null`

                            Defer loading for this member. Must resolve to the same value on every enabled member of the toolset.

                          - `enabled: optional boolean or null`

                            Whether this member is offered to the model. Default is per member, per the toolset's documentation. A member whose enabled resolves false is withheld from the served schema.

                        - `left_mouse_down: optional BetaComputerLeftMouseDownConfig or null`

                          `left_mouse_down`'s config overrides.

                          - `defer_loading: optional boolean or null`

                            Defer loading for this member. Must resolve to the same value on every enabled member of the toolset.

                          - `enabled: optional boolean or null`

                            Whether this member is offered to the model. Default is per member, per the toolset's documentation. A member whose enabled resolves false is withheld from the served schema.

                        - `left_mouse_up: optional BetaComputerLeftMouseUpConfig or null`

                          `left_mouse_up`'s config overrides.

                          - `defer_loading: optional boolean or null`

                            Defer loading for this member. Must resolve to the same value on every enabled member of the toolset.

                          - `enabled: optional boolean or null`

                            Whether this member is offered to the model. Default is per member, per the toolset's documentation. A member whose enabled resolves false is withheld from the served schema.

                        - `middle_click: optional BetaComputerMiddleClickConfig or null`

                          `middle_click`'s config overrides.

                          - `defer_loading: optional boolean or null`

                            Defer loading for this member. Must resolve to the same value on every enabled member of the toolset.

                          - `enabled: optional boolean or null`

                            Whether this member is offered to the model. Default is per member, per the toolset's documentation. A member whose enabled resolves false is withheld from the served schema.

                        - `mouse_move: optional BetaComputerMouseMoveConfig or null`

                          `mouse_move`'s config overrides.

                          - `defer_loading: optional boolean or null`

                            Defer loading for this member. Must resolve to the same value on every enabled member of the toolset.

                          - `enabled: optional boolean or null`

                            Whether this member is offered to the model. Default is per member, per the toolset's documentation. A member whose enabled resolves false is withheld from the served schema.

                        - `right_click: optional BetaComputerRightClickConfig or null`

                          `right_click`'s config overrides.

                          - `defer_loading: optional boolean or null`

                            Defer loading for this member. Must resolve to the same value on every enabled member of the toolset.

                          - `enabled: optional boolean or null`

                            Whether this member is offered to the model. Default is per member, per the toolset's documentation. A member whose enabled resolves false is withheld from the served schema.

                        - `screenshot: optional BetaComputerScreenshotConfig or null`

                          `screenshot`'s config overrides.

                          - `defer_loading: optional boolean or null`

                            Defer loading for this member. Must resolve to the same value on every enabled member of the toolset.

                          - `enabled: optional boolean or null`

                            Whether this member is offered to the model. Default is per member, per the toolset's documentation. A member whose enabled resolves false is withheld from the served schema.

                        - `scroll: optional BetaComputerScrollConfig or null`

                          `scroll`'s config overrides.

                          - `defer_loading: optional boolean or null`

                            Defer loading for this member. Must resolve to the same value on every enabled member of the toolset.

                          - `enabled: optional boolean or null`

                            Whether this member is offered to the model. Default is per member, per the toolset's documentation. A member whose enabled resolves false is withheld from the served schema.

                        - `triple_click: optional BetaComputerTripleClickConfig or null`

                          `triple_click`'s config overrides.

                          - `defer_loading: optional boolean or null`

                            Defer loading for this member. Must resolve to the same value on every enabled member of the toolset.

                          - `enabled: optional boolean or null`

                            Whether this member is offered to the model. Default is per member, per the toolset's documentation. A member whose enabled resolves false is withheld from the served schema.

                        - `wait: optional BetaComputerWaitConfig or null`

                          `wait`'s config overrides.

                          - `defer_loading: optional boolean or null`

                            Defer loading for this member. Must resolve to the same value on every enabled member of the toolset.

                          - `enabled: optional boolean or null`

                            Whether this member is offered to the model. Default is per member, per the toolset's documentation. A member whose enabled resolves false is withheld from the served schema.

                        - `zoom: optional BetaComputerZoomConfig or null`

                          `zoom`'s config overrides.

                          - `defer_loading: optional boolean or null`

                            Defer loading for this member. Must resolve to the same value on every enabled member of the toolset.

                          - `enabled: optional boolean or null`

                            Whether this member is offered to the model. Default is per member, per the toolset's documentation. A member whose enabled resolves false is withheld from the served schema.

                    - `BetaToolTextEditor20250124 object`

                      - `type: "text_editor_20250124"`

                      - `name: "str_replace_editor"`

                        Name of the tool.

                        This is how the tool will be called by the model and in `tool_use` blocks.

                      - `allowed_callers: optional array of "direct" or "code_execution_20250825" or "code_execution_20260120" or "code_execution_20260521"`

                        - `"direct"`

                        - `"code_execution_20250825"`

                        - `"code_execution_20260120"`

                        - `"code_execution_20260521"`

                      - `cache_control: optional BetaCacheControlEphemeral or null`

                        Create a cache control breakpoint at this content block.

                      - `defer_loading: optional boolean`

                        If true, tool will not be included in initial system prompt. Only loaded when returned via tool_reference from tool search.

                      - `input_examples: optional array of map[unknown]`

                      - `strict: optional boolean`

                        When true, guarantees schema validation on tool names and inputs

                    - `BetaToolTextEditor20250429 object`

                      - `type: "text_editor_20250429"`

                      - `name: "str_replace_based_edit_tool"`

                        Name of the tool.

                        This is how the tool will be called by the model and in `tool_use` blocks.

                      - `allowed_callers: optional array of "direct" or "code_execution_20250825" or "code_execution_20260120" or "code_execution_20260521"`

                        - `"direct"`

                        - `"code_execution_20250825"`

                        - `"code_execution_20260120"`

                        - `"code_execution_20260521"`

                      - `cache_control: optional BetaCacheControlEphemeral or null`

                        Create a cache control breakpoint at this content block.

                      - `defer_loading: optional boolean`

                        If true, tool will not be included in initial system prompt. Only loaded when returned via tool_reference from tool search.

                      - `input_examples: optional array of map[unknown]`

                      - `strict: optional boolean`

                        When true, guarantees schema validation on tool names and inputs

                    - `BetaToolTextEditor20250728 object`

                      - `type: "text_editor_20250728"`

                      - `name: "str_replace_based_edit_tool"`

                        Name of the tool.

                        This is how the tool will be called by the model and in `tool_use` blocks.

                      - `allowed_callers: optional array of "direct" or "code_execution_20250825" or "code_execution_20260120" or "code_execution_20260521"`

                        - `"direct"`

                        - `"code_execution_20250825"`

                        - `"code_execution_20260120"`

                        - `"code_execution_20260521"`

                      - `cache_control: optional BetaCacheControlEphemeral or null`

                        Create a cache control breakpoint at this content block.

                      - `defer_loading: optional boolean`

                        If true, tool will not be included in initial system prompt. Only loaded when returned via tool_reference from tool search.

                      - `input_examples: optional array of map[unknown]`

                      - `max_characters: optional number or null`

                        Maximum number of characters to display when viewing a file. If not specified, defaults to displaying the full file.

                        minimum: 1

                      - `strict: optional boolean`

                        When true, guarantees schema validation on tool names and inputs

                    - `BetaWebSearchTool20250305 object`

                      - `type: "web_search_20250305"`

                      - `name: "web_search"`

                        Name of the tool.

                        This is how the tool will be called by the model and in `tool_use` blocks.

                      - `allowed_callers: optional array of "direct" or "code_execution_20250825" or "code_execution_20260120" or "code_execution_20260521"`

                        - `"direct"`

                        - `"code_execution_20250825"`

                        - `"code_execution_20260120"`

                        - `"code_execution_20260521"`

                      - `allowed_domains: optional array of string or null`

                        If provided, only these domains will be included in results. Cannot be used alongside `blocked_domains`.

                      - `blocked_domains: optional array of string or null`

                        If provided, these domains will never appear in results. Cannot be used alongside `allowed_domains`.

                      - `cache_control: optional BetaCacheControlEphemeral or null`

                        Create a cache control breakpoint at this content block.

                      - `defer_loading: optional boolean`

                        If true, tool will not be included in initial system prompt. Only loaded when returned via tool_reference from tool search.

                      - `max_uses: optional number or null`

                        Maximum number of times the tool can be used in the API request.

                        minimum: 1

                      - `strict: optional boolean`

                        When true, guarantees schema validation on tool names and inputs

                      - `user_location: optional BetaUserLocation or null`

                        Parameters for the user's location. Used to provide more relevant search results.

                        - `type: "approximate"`

                        - `city: optional string or null`

                          The city of the user.

                          minLength: 1, maxLength: 255

                        - `country: optional string or null`

                          The two letter [ISO country code](https://en.wikipedia.org/wiki/ISO_3166-1_alpha-2) of the user.

                          minLength: 2, maxLength: 2

                        - `region: optional string or null`

                          The region of the user.

                          minLength: 1, maxLength: 255

                        - `timezone: optional string or null`

                          The [IANA timezone](https://nodatime.org/TimeZones) of the user.

                          minLength: 1, maxLength: 255

                    - `BetaWebFetchTool20250910 object`

                      - `type: "web_fetch_20250910"`

                      - `name: "web_fetch"`

                        Name of the tool.

                        This is how the tool will be called by the model and in `tool_use` blocks.

                      - `allowed_callers: optional array of "direct" or "code_execution_20250825" or "code_execution_20260120" or "code_execution_20260521"`

                        - `"direct"`

                        - `"code_execution_20250825"`

                        - `"code_execution_20260120"`

                        - `"code_execution_20260521"`

                      - `allowed_domains: optional array of string or null`

                        List of domains to allow fetching from

                      - `blocked_domains: optional array of string or null`

                        List of domains to block fetching from

                      - `cache_control: optional BetaCacheControlEphemeral or null`

                        Create a cache control breakpoint at this content block.

                      - `citations: optional BetaCitationsConfigParam or null`

                        Citations configuration for fetched documents. Citations are disabled by default.

                      - `defer_loading: optional boolean`

                        If true, tool will not be included in initial system prompt. Only loaded when returned via tool_reference from tool search.

                      - `max_content_tokens: optional number or null`

                        Maximum number of tokens used by including web page text content in the context. The limit is approximate and does not apply to binary content such as PDFs.

                        minimum: 1

                      - `max_uses: optional number or null`

                        Maximum number of times the tool can be used in the API request.

                        minimum: 1

                      - `strict: optional boolean`

                        When true, guarantees schema validation on tool names and inputs

                      - `url_sources: optional BetaWebFetchURLSources or null`

                        Which sources contribute to the set of URLs the tool may fetch. Omitted means every source.

                        - `client_tool_results: optional BetaWebFetchURLSourceAll or BetaWebFetchURLSourceNone or BetaWebFetchURLSourceOnly or BetaWebFetchURLSourceExcept`

                          Which client tools' results contribute fetchable URLs: "all", "none", or an only or except list of client tool names from tools[].

                          - `BetaWebFetchURLSourceAll object`

                            The `url_sources` variant under which a source contributes in
                            full: every result of the tool filter's source, or all user input.

                            - `type: "all"`

                          - `BetaWebFetchURLSourceNone object`

                            The `url_sources` variant under which a source contributes nothing:
                            no result of the tool filter's source, or no user input.

                            - `type: "none"`

                          - `BetaWebFetchURLSourceOnly object`

                            The tool filter variant under which only the named tools' results
                            contribute.

                            - `type: "only"`

                            - `tools: array of BetaWebFetchURLSourceToolReference`

                              - `type: "tool_reference"`

                              - `name: string`

                          - `BetaWebFetchURLSourceExcept object`

                            The tool filter variant under which every result but the named
                            tools' contributes.

                            - `type: "except"`

                            - `tools: array of BetaWebFetchURLSourceToolReference`

                              - `type: "tool_reference"`

                              - `name: string`

                        - `server_tool_results: optional BetaWebFetchURLSourceAll or BetaWebFetchURLSourceNone or BetaWebFetchURLSourceOnly or BetaWebFetchURLSourceExcept`

                          Which server tools' results contribute fetchable URLs: "all", "none", or an only or except list of server tool names from tools[]; only web_search and web_fetch results ever contribute.

                          - `BetaWebFetchURLSourceAll object`

                            The `url_sources` variant under which a source contributes in
                            full: every result of the tool filter's source, or all user input.

                          - `BetaWebFetchURLSourceNone object`

                            The `url_sources` variant under which a source contributes nothing:
                            no result of the tool filter's source, or no user input.

                          - `BetaWebFetchURLSourceOnly object`

                            The tool filter variant under which only the named tools' results
                            contribute.

                          - `BetaWebFetchURLSourceExcept object`

                            The tool filter variant under which every result but the named
                            tools' contributes.

                        - `user_input: optional BetaWebFetchURLSourceAll or BetaWebFetchURLSourceNone`

                          Whether URLs in user messages are fetchable: "all" or "none".

                          - `BetaWebFetchURLSourceAll object`

                            The `url_sources` variant under which a source contributes in
                            full: every result of the tool filter's source, or all user input.

                          - `BetaWebFetchURLSourceNone object`

                            The `url_sources` variant under which a source contributes nothing:
                            no result of the tool filter's source, or no user input.

                    - `BetaWebSearchTool20260209 object`

                      - `type: "web_search_20260209"`

                      - `name: "web_search"`

                        Name of the tool.

                        This is how the tool will be called by the model and in `tool_use` blocks.

                      - `allowed_callers: optional array of "direct" or "code_execution_20250825" or "code_execution_20260120" or "code_execution_20260521"`

                        - `"direct"`

                        - `"code_execution_20250825"`

                        - `"code_execution_20260120"`

                        - `"code_execution_20260521"`

                      - `allowed_domains: optional array of string or null`

                        If provided, only these domains will be included in results. Cannot be used alongside `blocked_domains`.

                      - `blocked_domains: optional array of string or null`

                        If provided, these domains will never appear in results. Cannot be used alongside `allowed_domains`.

                      - `cache_control: optional BetaCacheControlEphemeral or null`

                        Create a cache control breakpoint at this content block.

                      - `defer_loading: optional boolean`

                        If true, tool will not be included in initial system prompt. Only loaded when returned via tool_reference from tool search.

                      - `max_uses: optional number or null`

                        Maximum number of times the tool can be used in the API request.

                        minimum: 1

                      - `strict: optional boolean`

                        When true, guarantees schema validation on tool names and inputs

                      - `user_location: optional BetaUserLocation or null`

                        Parameters for the user's location. Used to provide more relevant search results.

                    - `BetaWebFetchTool20260209 object`

                      - `type: "web_fetch_20260209"`

                      - `name: "web_fetch"`

                        Name of the tool.

                        This is how the tool will be called by the model and in `tool_use` blocks.

                      - `allowed_callers: optional array of "direct" or "code_execution_20250825" or "code_execution_20260120" or "code_execution_20260521"`

                        - `"direct"`

                        - `"code_execution_20250825"`

                        - `"code_execution_20260120"`

                        - `"code_execution_20260521"`

                      - `allowed_domains: optional array of string or null`

                        List of domains to allow fetching from

                      - `blocked_domains: optional array of string or null`

                        List of domains to block fetching from

                      - `cache_control: optional BetaCacheControlEphemeral or null`

                        Create a cache control breakpoint at this content block.

                      - `citations: optional BetaCitationsConfigParam or null`

                        Citations configuration for fetched documents. Citations are disabled by default.

                      - `defer_loading: optional boolean`

                        If true, tool will not be included in initial system prompt. Only loaded when returned via tool_reference from tool search.

                      - `max_content_tokens: optional number or null`

                        Maximum number of tokens used by including web page text content in the context. The limit is approximate and does not apply to binary content such as PDFs.

                        minimum: 1

                      - `max_uses: optional number or null`

                        Maximum number of times the tool can be used in the API request.

                        minimum: 1

                      - `strict: optional boolean`

                        When true, guarantees schema validation on tool names and inputs

                      - `url_sources: optional BetaWebFetchURLSources or null`

                        Which sources contribute to the set of URLs the tool may fetch. Omitted means every source.

                    - `BetaWebFetchTool20260309 object`

                      Web fetch tool with use_cache parameter for bypassing cached content.

                      - `type: "web_fetch_20260309"`

                      - `name: "web_fetch"`

                        Name of the tool.

                        This is how the tool will be called by the model and in `tool_use` blocks.

                      - `allowed_callers: optional array of "direct" or "code_execution_20250825" or "code_execution_20260120" or "code_execution_20260521"`

                        - `"direct"`

                        - `"code_execution_20250825"`

                        - `"code_execution_20260120"`

                        - `"code_execution_20260521"`

                      - `allowed_domains: optional array of string or null`

                        List of domains to allow fetching from

                      - `blocked_domains: optional array of string or null`

                        List of domains to block fetching from

                      - `cache_control: optional BetaCacheControlEphemeral or null`

                        Create a cache control breakpoint at this content block.

                      - `citations: optional BetaCitationsConfigParam or null`

                        Citations configuration for fetched documents. Citations are disabled by default.

                      - `defer_loading: optional boolean`

                        If true, tool will not be included in initial system prompt. Only loaded when returned via tool_reference from tool search.

                      - `max_content_tokens: optional number or null`

                        Maximum number of tokens used by including web page text content in the context. The limit is approximate and does not apply to binary content such as PDFs.

                        minimum: 1

                      - `max_uses: optional number or null`

                        Maximum number of times the tool can be used in the API request.

                        minimum: 1

                      - `strict: optional boolean`

                        When true, guarantees schema validation on tool names and inputs

                      - `url_sources: optional BetaWebFetchURLSources or null`

                        Which sources contribute to the set of URLs the tool may fetch. Omitted means every source.

                      - `use_cache: optional boolean`

                        Whether to use cached content. Set to false to bypass the cache and fetch fresh content. Only set to false when the user explicitly requests fresh content or when fetching rapidly-changing sources.

                    - `BetaWebSearchTool20260318 object`

                      - `type: "web_search_20260318"`

                      - `name: "web_search"`

                        Name of the tool.

                        This is how the tool will be called by the model and in `tool_use` blocks.

                      - `allowed_callers: optional array of "direct" or "code_execution_20250825" or "code_execution_20260120" or "code_execution_20260521"`

                        - `"direct"`

                        - `"code_execution_20250825"`

                        - `"code_execution_20260120"`

                        - `"code_execution_20260521"`

                      - `allowed_domains: optional array of string or null`

                        If provided, only these domains will be included in results. Cannot be used alongside `blocked_domains`.

                      - `blocked_domains: optional array of string or null`

                        If provided, these domains will never appear in results. Cannot be used alongside `allowed_domains`.

                      - `cache_control: optional BetaCacheControlEphemeral or null`

                        Create a cache control breakpoint at this content block.

                      - `defer_loading: optional boolean`

                        If true, tool will not be included in initial system prompt. Only loaded when returned via tool_reference from tool search.

                      - `max_uses: optional number or null`

                        Maximum number of times the tool can be used in the API request.

                        minimum: 1

                      - `response_inclusion: optional "full" or "excluded"`

                        How this tool's result blocks appear in the API response when the result was consumed by a completed code_execution call in the same turn. 'full' returns the complete content (default). 'excluded' drops the nested server_tool_use and result block pair entirely. Results from direct calls, or from code_execution calls that paused before completing, are always returned in full so they can be sent back on the next turn.

                        - `"full"`

                        - `"excluded"`

                      - `strict: optional boolean`

                        When true, guarantees schema validation on tool names and inputs

                      - `user_location: optional BetaUserLocation or null`

                        Parameters for the user's location. Used to provide more relevant search results.

                    - `BetaWebFetchTool20260318 object`

                      - `type: "web_fetch_20260318"`

                      - `name: "web_fetch"`

                        Name of the tool.

                        This is how the tool will be called by the model and in `tool_use` blocks.

                      - `allowed_callers: optional array of "direct" or "code_execution_20250825" or "code_execution_20260120" or "code_execution_20260521"`

                        - `"direct"`

                        - `"code_execution_20250825"`

                        - `"code_execution_20260120"`

                        - `"code_execution_20260521"`

                      - `allowed_domains: optional array of string or null`

                        List of domains to allow fetching from

                      - `blocked_domains: optional array of string or null`

                        List of domains to block fetching from

                      - `cache_control: optional BetaCacheControlEphemeral or null`

                        Create a cache control breakpoint at this content block.

                      - `citations: optional BetaCitationsConfigParam or null`

                        Citations configuration for fetched documents. Citations are disabled by default.

                      - `defer_loading: optional boolean`

                        If true, tool will not be included in initial system prompt. Only loaded when returned via tool_reference from tool search.

                      - `max_content_tokens: optional number or null`

                        Maximum number of tokens used by including web page text content in the context. The limit is approximate and does not apply to binary content such as PDFs.

                        minimum: 1

                      - `max_uses: optional number or null`

                        Maximum number of times the tool can be used in the API request.

                        minimum: 1

                      - `response_inclusion: optional "full" or "excluded"`

                        How this tool's result blocks appear in the API response when the result was consumed by a completed code_execution call in the same turn. 'full' returns the complete content (default). 'excluded' drops the nested server_tool_use and result block pair entirely. Results from direct calls, or from code_execution calls that paused before completing, are always returned in full so they can be sent back on the next turn.

                        - `"full"`

                        - `"excluded"`

                      - `strict: optional boolean`

                        When true, guarantees schema validation on tool names and inputs

                      - `url_sources: optional BetaWebFetchURLSources or null`

                        Which sources contribute to the set of URLs the tool may fetch. Omitted means every source.

                      - `use_cache: optional boolean`

                        Whether to use cached content. Set to false to bypass the cache and fetch fresh content. Only set to false when the user explicitly requests fresh content or when fetching rapidly-changing sources.

                    - `BetaAdvisorTool20260301 object`

                      - `type: "advisor_20260301"`

                      - `model: Model`

                        The model that will complete your prompt.

                        See [models](https://docs.anthropic.com/en/docs/models-overview) for additional details and options.

                        - `"claude-opus-5-6"`

                          Powerful intelligence for coding, knowledge work, and long-running agents

                        - `"claude-sonnet-5-6"`

                          Efficient model for coding and agents

                        - `"claude-fable-5-2"`

                          Built for the most ambitious work in coding, enterprise workflows, and the sciences

                        - `"claude-mythos-5-2"`

                          Built for the most demanding cybersecurity and life sciences research, available through verification programs

                        - `"claude-haiku-5-5"`

                          Fastest model for high-volume, real-time tasks

                        - `"claude-sonnet-5-5"`

                          Efficient model for coding and agents

                        - `"claude-fable-5-1"`

                          Frontier intelligence for ambitious tasks across coding, scientific discovery, and enterprise workflows

                        - `"claude-opus-5-5"`

                          Powerful intelligence for coding, knowledge work, and long-running agents

                        - `"claude-mythos-5-1"`

                          Our most capable model for cybersecurity and biology research, available through trusted access programs

                        - `"claude-sonnet-5"`

                          Efficient model for coding and agents

                        - `"claude-fable-5"`

                          Next generation of intelligence for the hardest knowledge work and coding problems

                        - `"claude-mythos-5"`

                          Most capable model for cybersecurity and biology research

                        - `"claude-opus-5"`

                          Powerful intelligence for long-running agents and coding

                        - `"claude-opus-4-8"`

                          Powerful intelligence for long-running agents and coding

                        - `"claude-opus-4-7"`

                          Powerful intelligence for long-running agents and coding

                        - `"claude-opus-4-6"`

                          Powerful intelligence for long-running agents and coding

                        - `"claude-sonnet-4-6"`

                          Best combination of speed and intelligence

                        - `"claude-haiku-4-5"`

                        - `"claude-haiku-4-5-20251001"`

                        - `"claude-opus-4-5"`

                          **Deprecated**: Will reach end-of-life on January 22, 2027. Please migrate to claude-opus-5-5. Visit https://docs.anthropic.com/en/docs/resources/model-deprecations for more information.

                          Powerful intelligence for long-running agents and coding

                        - `"claude-opus-4-5-20251101"`

                          **Deprecated**: Will reach end-of-life on January 22, 2027. Please migrate to claude-opus-5-5. Visit https://docs.anthropic.com/en/docs/resources/model-deprecations for more information.

                          Powerful intelligence for long-running agents and coding

                        - `string`

                      - `name: "advisor"`

                        Name of the tool.

                        This is how the tool will be called by the model and in `tool_use` blocks.

                      - `allowed_callers: optional array of "direct" or "code_execution_20250825" or "code_execution_20260120" or "code_execution_20260521"`

                        - `"direct"`

                        - `"code_execution_20250825"`

                        - `"code_execution_20260120"`

                        - `"code_execution_20260521"`

                      - `cache_control: optional BetaCacheControlEphemeral or null`

                        Create a cache control breakpoint at this content block.

                      - `caching: optional BetaCacheControlEphemeral or null`

                        Caching for the advisor's own prompt. When set, each advisor call writes a cache entry at the given TTL so subsequent calls in the same conversation read the stable prefix. When omitted, the advisor prompt is not cached.

                      - `defer_loading: optional boolean`

                        If true, tool will not be included in initial system prompt. Only loaded when returned via tool_reference from tool search.

                      - `max_tokens: optional number or null`

                        Bounds the advisor's total output (thinking + text) per call. When the advisor hits this cap, the returned advisor_result or advisor_redacted_result block carries stop_reason='max_tokens', and a truncation note is appended to the advice text the worker model sees (inside the encrypted blob in redacted mode). When set, the API also passes the advisor its remaining-token budget, so the advisor shapes its output toward the cap. When omitted, the advisor model's default output cap applies and the API doesn't pass a budget.

                        minimum: 1024

                      - `max_uses: optional number or null`

                        Maximum number of times the tool can be used in the API request.

                        minimum: 1

                      - `strict: optional boolean`

                        When true, guarantees schema validation on tool names and inputs

                    - `BetaToolSearchToolBM25_20251119 object`

                      - `type: "tool_search_tool_bm25_20251119" or "tool_search_tool_bm25"`

                        - `"tool_search_tool_bm25_20251119"`

                        - `"tool_search_tool_bm25"`

                      - `name: "tool_search_tool_bm25"`

                        Name of the tool.

                        This is how the tool will be called by the model and in `tool_use` blocks.

                      - `allowed_callers: optional array of "direct" or "code_execution_20250825" or "code_execution_20260120" or "code_execution_20260521"`

                        - `"direct"`

                        - `"code_execution_20250825"`

                        - `"code_execution_20260120"`

                        - `"code_execution_20260521"`

                      - `cache_control: optional BetaCacheControlEphemeral or null`

                        Create a cache control breakpoint at this content block.

                      - `defer_loading: optional boolean`

                        If true, tool will not be included in initial system prompt. Only loaded when returned via tool_reference from tool search.

                      - `strict: optional boolean`

                        When true, guarantees schema validation on tool names and inputs

                    - `BetaToolSearchToolRegex20251119 object`

                      - `type: "tool_search_tool_regex_20251119" or "tool_search_tool_regex"`

                        - `"tool_search_tool_regex_20251119"`

                        - `"tool_search_tool_regex"`

                      - `name: "tool_search_tool_regex"`

                        Name of the tool.

                        This is how the tool will be called by the model and in `tool_use` blocks.

                      - `allowed_callers: optional array of "direct" or "code_execution_20250825" or "code_execution_20260120" or "code_execution_20260521"`

                        - `"direct"`

                        - `"code_execution_20250825"`

                        - `"code_execution_20260120"`

                        - `"code_execution_20260521"`

                      - `cache_control: optional BetaCacheControlEphemeral or null`

                        Create a cache control breakpoint at this content block.

                      - `defer_loading: optional boolean`

                        If true, tool will not be included in initial system prompt. Only loaded when returned via tool_reference from tool search.

                      - `strict: optional boolean`

                        When true, guarantees schema validation on tool names and inputs

                    - `BetaMCPToolset object`

                      Configuration for a group of tools from an MCP server.

                      Allows configuring enabled status and defer_loading for all tools
                      from an MCP server, with optional per-tool overrides.

                      - `type: "mcp_toolset"`

                      - `mcp_server_name: string`

                        Name of the MCP server to configure tools for

                        minLength: 1, maxLength: 255

                      - `cache_control: optional BetaCacheControlEphemeral or null`

                        Create a cache control breakpoint at this content block.

                      - `configs: optional map[BetaMCPToolConfig] or null`

                        Configuration overrides for specific tools, keyed by tool name

                        - `defer_loading: optional boolean`

                        - `enabled: optional boolean`

                      - `default_config: optional BetaMCPToolDefaultConfig`

                        Default configuration applied to all tools from this server

                        - `defer_loading: optional boolean`

                        - `enabled: optional boolean`

                      - `tools: optional array of BetaMCPToolParam or null`

                        The server's tool listing, pinned: when present, the server is not asked for its tools before sampling and exactly these entries, with `default_config` and `configs` applied, are the toolset's tools. Copy it from the `mcp_tool_listing` block of an earlier response.

                        - `input_schema: map[unknown]`

                          The tool's input schema as the MCP server lists it, verbatim.

                        - `name: string`

                          The tool's name as the MCP server lists it (not prefixed with the server name).

                          minLength: 1

                        - `description: optional string or null`

                          The tool's description as the MCP server lists it.

                    - `BetaWaitTool20261101 object`

                      The tool that the model calls when it has nothing to do until a running
                      tool call has a result.

                      Declare it from the first request of a conversation, so that `tools` does not
                      change midway. A request must declare it once `messages` holds a `tool_result`
                      whose `status` is `running`, or a later result for the same call.

                      The API does not wait. After a `wait` call, send your next request when a
                      result is ready, or when any `timeout_seconds` in the `wait` call's input or
                      your `max_wait_seconds` has passed. In that request, answer the `wait` call
                      with a `tool_result` of its own, and send each ready result as a `tool_result`
                      with the `tool_use_id` of the call that it belongs to.

                      - `type: "wait_20261101"`

                      - `name: "wait"`

                        Name of the tool.

                        This is how the tool will be called by the model and in `tool_use` blocks.

                      - `cache_control: optional BetaCacheControlEphemeral or null`

                        Create a cache control breakpoint at this content block.

                      - `max_wait_seconds: optional number`

                        The longest that one wait may last, in seconds. The model is told this limit. The API does not enforce it, so your code must end the wait.

                        minimum: 1, maximum: 86400

              - `cache_control: optional BetaCacheControlEphemeral or null`

                Create a cache control breakpoint at this content block.

            - `BetaRequestToolRemovalBlock object`

              Mid-conversation directive to withdraw a tool.

              `tool` references a tool (or MCP toolset) by name: one declared in the
              request's `tools` or defined earlier in `messages`. It is no longer
              offered to the model from this point in the conversation onward.

              - `type: "tool_removal"`

              - `tool: BetaToolChangeToolReference or BetaToolChangeMCPToolReference or BetaToolChangeMCPToolsetReference`

                - `BetaToolChangeToolReference object`

                  Reference to a single tool, by the name the model uses to call it: a
                  tool declared in `tools` or defined by an earlier `tool_addition`
                  block. Does not accept the composed `{server}_{name}` form the server
                  assigns to MCP-resolved tools; use `mcp_tool_reference` or
                  `mcp_toolset_reference` for those.

                - `BetaToolChangeMCPToolReference object`

                  Reference to a single MCP tool by its server and remote name; the
                  same `server_name`/`name` pair `mcp_tool_use` carries.

                - `BetaToolChangeMCPToolsetReference object`

                  Reference to every tool in the named MCP server's toolset.

              - `cache_control: optional BetaCacheControlEphemeral or null`

                Create a cache control breakpoint at this content block.

        - `BetaRequestToolAdditionBlock object`

          Mid-conversation directive to make a tool available.

          `tool` is a reference to a tool (or MCP toolset) declared in the
          request's `tools`. Under the `inline-tools-2026-09-15` beta it may
          instead be a reference to a tool defined earlier in `messages`, or a
          `tool_definition` object that carries an inline tool definition in
          `definition` (the same object a `tools` entry holds). An `mcp_toolset`
          definition also requires `mcp-client-2026-09-15` or a later MCP beta. The tool is
          offered to the model from this point in the conversation onward.

        - `BetaRequestToolRemovalBlock object`

          Mid-conversation directive to withdraw a tool.

          `tool` references a tool (or MCP toolset) by name: one declared in the
          request's `tools` or defined earlier in `messages`. It is no longer
          offered to the model from this point in the conversation onward.

        - `BetaMCPToolListingBlockParam object`

          The tool listing an MCP server returned while an earlier response was
          produced, as that response carried it. Send the assistant message back
          unchanged, this block included, and the server uses this listing for the
          matching `mcp_toolset` instead of asking the MCP server again.

          - `type: "mcp_tool_listing"`

          - `mcp_server_name: string`

            The name of the MCP server this listing came from, as `mcp_servers` declares it.

            minLength: 1, maxLength: 255

          - `tools: array of BetaMCPToolParam`

            The server's tools, exactly as the response listed them.

            - `input_schema: map[unknown]`

              The tool's input schema as the MCP server lists it, verbatim.

            - `name: string`

              The tool's name as the MCP server lists it (not prefixed with the server name).

              minLength: 1

            - `description: optional string or null`

              The tool's description as the MCP server lists it.

        - `BetaFallbackBlockParam object`

          A `fallback` block echoed back from a prior response.

          Accepted in `messages[].content` and not rendered into the prompt; not
          validated against the request's `fallbacks` chain or top-level `model`.

          When you send the assistant turn back, keep this block in its
          original position. The block marks the boundary between content produced
          before and after a fallback hop, and the server relies on that boundary
          to validate the turn: when thinking runs flank the boundary, omitting
          the block merges them into one span the server cannot validate (the
          request is rejected), and moving it into the middle of a single run is
          likewise rejected; between non-thinking blocks the block's placement has
          no effect on thinking validation.

          Some blocks from before the turn's final `fallback` block must be left
          out when you send the turn back, and no `tool_result` is sent for a
          `tool_use` block you left out.

          See the [refusals and fallback guide](https://platform.claude.com/docs/en/build-with-claude/refusals-and-fallback?sdk=http#continuing-the-conversation) to learn which blocks to keep.

          - `type: "fallback"`

          - `from: BetaFallbackInfoParam`

            Identifies one hop of a fallback transition.

            - `model: Model`

              The model that will complete your prompt.

              See [models](https://docs.anthropic.com/en/docs/models-overview) for additional details and options.

          - `to: BetaFallbackInfoParam`

            Identifies one hop of a fallback transition.

          - `trigger: optional unknown`

            The response block's `trigger`, echoed verbatim. Accepted and ignored by the server; any object or `null` is allowed.

    - `role: "user"`

  - `BetaAssistantMessageParam object`

    - `content: BetaMessageContentParam`

    - `role: "assistant"`

  - `BetaSystemMessageParam object`

    - `role: "system"`

    - `clear_at: optional "next_user_message" or "never" or null`

      How long this system message's text stays in front of the model. `"never"` (the default) renders it on every request that includes it. `"next_user_message"` renders it only for the user turn it follows: once a later `role: "user"` message exists in `messages` the message stays in the array (send it unchanged) but is no longer shown to the model. Only permitted on `role: "system"` messages.

      - `"next_user_message"`

      - `"never"`

    - `content: optional string or array of BetaTextBlockParam or BetaRequestToolAdditionBlock or BetaRequestToolRemovalBlock`

      - `string`

      - `Blocks = array of BetaTextBlockParam or BetaRequestToolAdditionBlock or BetaRequestToolRemovalBlock`

        - `BetaTextBlockParam object`

        - `BetaRequestToolAdditionBlock object`

          Mid-conversation directive to make a tool available.

          `tool` is a reference to a tool (or MCP toolset) declared in the
          request's `tools`. Under the `inline-tools-2026-09-15` beta it may
          instead be a reference to a tool defined earlier in `messages`, or a
          `tool_definition` object that carries an inline tool definition in
          `definition` (the same object a `tools` entry holds). An `mcp_toolset`
          definition also requires `mcp-client-2026-09-15` or a later MCP beta. The tool is
          offered to the model from this point in the conversation onward.

        - `BetaRequestToolRemovalBlock object`

          Mid-conversation directive to withdraw a tool.

          `tool` references a tool (or MCP toolset) by name: one declared in the
          request's `tools` or defined earlier in `messages`. It is no longer
          offered to the model from this point in the conversation onward.

    - `output_config: optional BetaSystemMessageOutputConfig or null`

      Per-message output configuration on a role:"system" input message.

      Fields here apply per-turn; `format` remains top-level only. An
      empty `{}` is accepted on a message that carries content; a message
      with neither content nor output_config fields is rejected.

      - `effort: optional "low" or "medium" or "high" or 2 more or null`

        How much effort the model should put into its response. Higher effort levels may result in more thorough analysis but take longer.

        Valid values are `low`, `medium`, `high`, `xhigh`, or `max`.

        - `"low"`

        - `"medium"`

        - `"high"`

        - `"xhigh"`

        - `"max"`

### Beta Message Thread Param

- `BetaMessageThreadParam = BetaThreadCreateParams or BetaThreadContinueParams`

  Server-held conversation state (a Thread). `{"type": "create"}` asks the server to hold this conversation's state under the response's `id`; `{"type": "continue", "previous_message_id": ...}` resumes from a previous response so only the new turn's messages are sent. The response shape is unchanged.

  - `BetaThreadCreateParams object`

    Start holding conversation state under this response's `id`.

    - `type: "create"`

  - `BetaThreadContinueParams object`

    Resume from the response named by `previous_message_id`.

    - `type: "continue"`

    - `previous_message_id: string`

      The `id` of the previous response in this Thread.

### Beta Message Tokens Count

- `BetaMessageTokensCount object`

  - `context_management: BetaCountTokensContextManagementResponse or null`

    Information about context management applied to the message.

    - `original_input_tokens: number`

      The original token count before context management was applied

  - `input_tokens: number`

    The total number of tokens across the provided list of messages, system prompt, and tools.

### Beta Metadata

- `BetaMetadata object`

  - `user_id: optional string or null`

    An external identifier for the user who is associated with the request.

    This should be a uuid, hash value, or other opaque identifier. Anthropic may use this id to help detect abuse. Do not include any identifying information such as name, email address, or phone number.

    maxLength: 512

### Beta Model Context Window Exceeded Stop Details

- `BetaModelContextWindowExceededStopDetails object`

  The turn filled the model's context window.

  - `type: "model_context_window_exceeded"`

    default: model_context_window_exceeded

### Beta Output Config

- `BetaOutputConfig object`

  - `effort: optional "low" or "medium" or "high" or 2 more or null`

    How much effort the model should put into its response. Higher effort levels may result in more thorough analysis but take longer.

    Valid values are `low`, `medium`, `high`, `xhigh`, or `max`.

    - `"low"`

    - `"medium"`

    - `"high"`

    - `"xhigh"`

    - `"max"`

  - `format: optional BetaJSONOutputFormat or null`

    A schema to specify Claude's output format in responses. See [structured outputs](https://platform.claude.com/docs/en/build-with-claude/structured-outputs?sdk=http)

    - `type: "json_schema"`

    - `schema: map[unknown]`

      The JSON schema of the format

  - `task_budget: optional BetaTokenTaskBudget or null`

    Configuration for token budget tracking across contexts.

    - `type: "tokens"`

      The budget type. Currently only 'tokens' is supported.

    - `total: number`

      Total token budget across all contexts in the session.

      minimum: 1024

    - `remaining: optional number or null`

      Remaining tokens in the budget. Use this to track usage across contexts when implementing compaction client-side. Defaults to total if not provided.

      minimum: 0

### Beta Output Tokens Details

- `BetaOutputTokensDetails object`

  - `thinking_tokens: number`

    Number of output tokens the model generated as internal reasoning, including
    the thinking-block delimiter tokens.

    Reflects the raw reasoning the model produced, not the (possibly shorter)
    summarized thinking text returned in the response body. It may differ from the model's exact
    generation count by a small number of tokens. Always ≤ `output_tokens`;
    `output_tokens - thinking_tokens` approximates the non-reasoning output.

    default: 0, minimum: 0

### Beta Pause Stop Details

- `BetaPauseStopDetails object`

  The server paused the turn. The caller continues it by sending the request again with the response's content at the end of `messages` in an `assistant` message. That request also sends the token, or disables `resumption`.

  - `type: "pause_turn"`

    default: pause_turn

  - `resumption: BetaStopDetailsResumption`

    Whether this stop has a token.

    - `BetaResumptionAvailable object`

      This stop has a token.

      - `type: "available"`

        default: available

      - `token: string`

        Opaque token that continues the turn. Send the request again with the response's content at the end of `messages` in an `assistant` message, and `resumption` set to `{"type": "enabled", "token": "..."}`, using this value as the token.

        Store the token and send it back unchanged, within 24 hours. It can be far larger than the rest of the response, and its size and encoding can change.

    - `BetaResumptionUnavailable object`

      This stop has no token.

      - `type: "unavailable"`

        default: unavailable

### Beta Plain Text Source

- `BetaPlainTextSource object`

  - `type: "text"`

  - `data: string`

  - `media_type: "text/plain"`

### Beta Raw Content Block Delta

- `BetaRawContentBlockDelta = BetaTextDelta or BetaInputJSONDelta or BetaCitationsDelta or 3 more`

  - `BetaTextDelta object`

    - `type: "text_delta"`

      default: text_delta

    - `text: string`

  - `BetaInputJSONDelta object`

    - `type: "input_json_delta"`

      default: input_json_delta

    - `partial_json: string`

  - `BetaCitationsDelta object`

    - `type: "citations_delta"`

      default: citations_delta

    - `citation: BetaCitationCharLocation or BetaCitationPageLocation or BetaCitationContentBlockLocation or 2 more`

      - `BetaCitationCharLocation object`

        - `type: "char_location"`

          default: char_location

        - `cited_text: string`

        - `document_index: number`

          minimum: 0

        - `document_title: string or null`

        - `end_char_index: number`

        - `file_id: string or null`

        - `start_char_index: number`

          minimum: 0

      - `BetaCitationPageLocation object`

        - `type: "page_location"`

          default: page_location

        - `cited_text: string`

        - `document_index: number`

          minimum: 0

        - `document_title: string or null`

        - `end_page_number: number`

        - `file_id: string or null`

        - `start_page_number: number`

          minimum: 1

      - `BetaCitationContentBlockLocation object`

        - `type: "content_block_location"`

          default: content_block_location

        - `cited_text: string`

          The full text of the cited block range, concatenated.

          Always equals the contents of `content[start_block_index:end_block_index]` joined together. The text block is the minimal citable unit; this field is never a substring of a single block. Not counted toward output tokens, and not counted toward input tokens when sent back in subsequent turns.

        - `document_index: number`

          minimum: 0

        - `document_title: string or null`

        - `end_block_index: number`

          Exclusive 0-based end index of the cited block range in the source's `content` array.

          Always greater than `start_block_index`; a single-block citation has `end_block_index = start_block_index + 1`.

        - `file_id: string or null`

        - `start_block_index: number`

          0-based index of the first cited block in the source's `content` array.

          minimum: 0

      - `BetaCitationsWebSearchResultLocation object`

        - `type: "web_search_result_location"`

          default: web_search_result_location

        - `cited_text: string`

        - `encrypted_index: string`

        - `title: string or null`

          maxLength: 512

        - `url: string`

      - `BetaCitationSearchResultLocation object`

        - `type: "search_result_location"`

          default: search_result_location

        - `cited_text: string`

          The full text of the cited block range, concatenated.

          Always equals the contents of `content[start_block_index:end_block_index]` joined together. The text block is the minimal citable unit; this field is never a substring of a single block. Not counted toward output tokens, and not counted toward input tokens when sent back in subsequent turns.

        - `end_block_index: number`

          Exclusive 0-based end index of the cited block range in the source's `content` array.

          Always greater than `start_block_index`; a single-block citation has `end_block_index = start_block_index + 1`.

        - `search_result_index: number`

          0-based index of the cited search result among all `search_result` content blocks in the request, in the order they appear across messages and tool results.

          Counted separately from `document_index`; server-side web search results are not included in this count.

          minimum: 0

        - `source: string`

        - `start_block_index: number`

          0-based index of the first cited block in the source's `content` array.

          minimum: 0

        - `title: string or null`

  - `BetaThinkingDelta object`

    - `type: "thinking_delta"`

      default: thinking_delta

    - `estimated_tokens: number or null`

      Estimated number of thinking tokens generated since the previous count in this response. Sum the values across the response's `thinking_delta` events for a progress indicator. Present whenever the `thinking-token-count-2026-05-13` beta is set; `null` unless thinking text is being withheld (for example, when `thinking.display` is `"omitted"`) and a count is due. Each count is a non-negative multiple of a fixed quantum and the cadence is rate-limited, so this is a deliberately lossy display hint, not a billable count; `usage.output_tokens` remains authoritative.

    - `thinking: string`

      The incremental `thinking` text for this content block. Concatenate the `thinking` values of successive `thinking_delta` events to assemble the block's full `thinking` value.

  - `BetaSignatureDelta object`

    - `type: "signature_delta"`

      default: signature_delta

    - `signature: string`

      The `signature` for this thinking block: an opaque value used to verify that the block was generated by Claude when it is passed back to the API. Delivered in a `signature_delta` event just before the block's `content_block_stop` event.

  - `BetaCompactionContentBlockDelta object`

    - `type: "compaction_delta"`

      default: compaction_delta

    - `content: string or null`

    - `encrypted_content: string or null`

      Opaque metadata from prior compaction, to be round-tripped verbatim

### Beta Raw Content Block Delta Event

- `BetaRawContentBlockDeltaEvent object`

  - `type: "content_block_delta"`

    default: content_block_delta

  - `delta: BetaRawContentBlockDelta`

    - `BetaTextDelta object`

      - `type: "text_delta"`

        default: text_delta

      - `text: string`

    - `BetaInputJSONDelta object`

      - `type: "input_json_delta"`

        default: input_json_delta

      - `partial_json: string`

    - `BetaCitationsDelta object`

      - `type: "citations_delta"`

        default: citations_delta

      - `citation: BetaCitationCharLocation or BetaCitationPageLocation or BetaCitationContentBlockLocation or 2 more`

        - `BetaCitationCharLocation object`

          - `type: "char_location"`

            default: char_location

          - `cited_text: string`

          - `document_index: number`

            minimum: 0

          - `document_title: string or null`

          - `end_char_index: number`

          - `file_id: string or null`

          - `start_char_index: number`

            minimum: 0

        - `BetaCitationPageLocation object`

          - `type: "page_location"`

            default: page_location

          - `cited_text: string`

          - `document_index: number`

            minimum: 0

          - `document_title: string or null`

          - `end_page_number: number`

          - `file_id: string or null`

          - `start_page_number: number`

            minimum: 1

        - `BetaCitationContentBlockLocation object`

          - `type: "content_block_location"`

            default: content_block_location

          - `cited_text: string`

            The full text of the cited block range, concatenated.

            Always equals the contents of `content[start_block_index:end_block_index]` joined together. The text block is the minimal citable unit; this field is never a substring of a single block. Not counted toward output tokens, and not counted toward input tokens when sent back in subsequent turns.

          - `document_index: number`

            minimum: 0

          - `document_title: string or null`

          - `end_block_index: number`

            Exclusive 0-based end index of the cited block range in the source's `content` array.

            Always greater than `start_block_index`; a single-block citation has `end_block_index = start_block_index + 1`.

          - `file_id: string or null`

          - `start_block_index: number`

            0-based index of the first cited block in the source's `content` array.

            minimum: 0

        - `BetaCitationsWebSearchResultLocation object`

          - `type: "web_search_result_location"`

            default: web_search_result_location

          - `cited_text: string`

          - `encrypted_index: string`

          - `title: string or null`

            maxLength: 512

          - `url: string`

        - `BetaCitationSearchResultLocation object`

          - `type: "search_result_location"`

            default: search_result_location

          - `cited_text: string`

            The full text of the cited block range, concatenated.

            Always equals the contents of `content[start_block_index:end_block_index]` joined together. The text block is the minimal citable unit; this field is never a substring of a single block. Not counted toward output tokens, and not counted toward input tokens when sent back in subsequent turns.

          - `end_block_index: number`

            Exclusive 0-based end index of the cited block range in the source's `content` array.

            Always greater than `start_block_index`; a single-block citation has `end_block_index = start_block_index + 1`.

          - `search_result_index: number`

            0-based index of the cited search result among all `search_result` content blocks in the request, in the order they appear across messages and tool results.

            Counted separately from `document_index`; server-side web search results are not included in this count.

            minimum: 0

          - `source: string`

          - `start_block_index: number`

            0-based index of the first cited block in the source's `content` array.

            minimum: 0

          - `title: string or null`

    - `BetaThinkingDelta object`

      - `type: "thinking_delta"`

        default: thinking_delta

      - `estimated_tokens: number or null`

        Estimated number of thinking tokens generated since the previous count in this response. Sum the values across the response's `thinking_delta` events for a progress indicator. Present whenever the `thinking-token-count-2026-05-13` beta is set; `null` unless thinking text is being withheld (for example, when `thinking.display` is `"omitted"`) and a count is due. Each count is a non-negative multiple of a fixed quantum and the cadence is rate-limited, so this is a deliberately lossy display hint, not a billable count; `usage.output_tokens` remains authoritative.

      - `thinking: string`

        The incremental `thinking` text for this content block. Concatenate the `thinking` values of successive `thinking_delta` events to assemble the block's full `thinking` value.

    - `BetaSignatureDelta object`

      - `type: "signature_delta"`

        default: signature_delta

      - `signature: string`

        The `signature` for this thinking block: an opaque value used to verify that the block was generated by Claude when it is passed back to the API. Delivered in a `signature_delta` event just before the block's `content_block_stop` event.

    - `BetaCompactionContentBlockDelta object`

      - `type: "compaction_delta"`

        default: compaction_delta

      - `content: string or null`

      - `encrypted_content: string or null`

        Opaque metadata from prior compaction, to be round-tripped verbatim

  - `index: number`

  - `replayed: optional boolean`

    `true` when the response that returned the token already showed this output.

### Beta Raw Content Block Start Event

- `BetaRawContentBlockStartEvent object`

  - `type: "content_block_start"`

    default: content_block_start

  - `content_block: BetaTextBlock or BetaThinkingBlock or BetaRedactedThinkingBlock or 15 more`

    - `BetaTextBlock object`

      - `type: "text"`

        default: text

      - `citations: array of BetaTextCitation or null`

        Citations supporting the text block.

        The type of citation returned will depend on the type of document being cited. Citing a PDF results in `page_location`, plain text results in `char_location`, and content document results in `content_block_location`.

        - `BetaCitationCharLocation object`

          - `type: "char_location"`

            default: char_location

          - `cited_text: string`

          - `document_index: number`

            minimum: 0

          - `document_title: string or null`

          - `end_char_index: number`

          - `file_id: string or null`

          - `start_char_index: number`

            minimum: 0

        - `BetaCitationPageLocation object`

          - `type: "page_location"`

            default: page_location

          - `cited_text: string`

          - `document_index: number`

            minimum: 0

          - `document_title: string or null`

          - `end_page_number: number`

          - `file_id: string or null`

          - `start_page_number: number`

            minimum: 1

        - `BetaCitationContentBlockLocation object`

          - `type: "content_block_location"`

            default: content_block_location

          - `cited_text: string`

            The full text of the cited block range, concatenated.

            Always equals the contents of `content[start_block_index:end_block_index]` joined together. The text block is the minimal citable unit; this field is never a substring of a single block. Not counted toward output tokens, and not counted toward input tokens when sent back in subsequent turns.

          - `document_index: number`

            minimum: 0

          - `document_title: string or null`

          - `end_block_index: number`

            Exclusive 0-based end index of the cited block range in the source's `content` array.

            Always greater than `start_block_index`; a single-block citation has `end_block_index = start_block_index + 1`.

          - `file_id: string or null`

          - `start_block_index: number`

            0-based index of the first cited block in the source's `content` array.

            minimum: 0

        - `BetaCitationsWebSearchResultLocation object`

          - `type: "web_search_result_location"`

            default: web_search_result_location

          - `cited_text: string`

          - `encrypted_index: string`

          - `title: string or null`

            maxLength: 512

          - `url: string`

        - `BetaCitationSearchResultLocation object`

          - `type: "search_result_location"`

            default: search_result_location

          - `cited_text: string`

            The full text of the cited block range, concatenated.

            Always equals the contents of `content[start_block_index:end_block_index]` joined together. The text block is the minimal citable unit; this field is never a substring of a single block. Not counted toward output tokens, and not counted toward input tokens when sent back in subsequent turns.

          - `end_block_index: number`

            Exclusive 0-based end index of the cited block range in the source's `content` array.

            Always greater than `start_block_index`; a single-block citation has `end_block_index = start_block_index + 1`.

          - `search_result_index: number`

            0-based index of the cited search result among all `search_result` content blocks in the request, in the order they appear across messages and tool results.

            Counted separately from `document_index`; server-side web search results are not included in this count.

            minimum: 0

          - `source: string`

          - `start_block_index: number`

            0-based index of the first cited block in the source's `content` array.

            minimum: 0

          - `title: string or null`

      - `text: string`

    - `BetaThinkingBlock object`

      - `type: "thinking"`

        default: thinking

      - `signature: string`

        A value used to verify that this thinking block was generated by Claude when it is passed back to the API.

        This is an opaque field and should not be interpreted or parsed. When passing thinking blocks back to the API (required when using tools with extended thinking), pass them back exactly as received, with this field intact.

        See [extended thinking](https://platform.claude.com/docs/en/build-with-claude/extended-thinking?sdk=http) for details.

      - `thinking: string`

        The text of Claude's thinking process for this block.

    - `BetaRedactedThinkingBlock object`

      - `type: "redacted_thinking"`

        default: redacted_thinking

      - `data: string`

        The contents of this redacted thinking block, returned when portions of the model's thinking were safety-redacted. This field is opaque and encrypted, with no readable content.

        Pass `redacted_thinking` blocks back to the API unchanged when continuing a multi-turn conversation.

        See [extended thinking](https://platform.claude.com/docs/en/build-with-claude/extended-thinking?sdk=http#redacted-thinking-blocks) for details.

    - `BetaToolUseBlock object`

      - `type: "tool_use"`

        default: tool_use

      - `id: string`

        pattern: ^[a-zA-Z0-9_-]+$

      - `input: map[unknown]`

      - `name: string`

        minLength: 1

      - `caller: optional BetaDirectCaller or BetaServerToolCaller or BetaServerToolCaller20260120`

        - `BetaDirectCaller object`

          Tool invocation directly from the model.

          - `type: "direct"`

        - `BetaServerToolCaller object`

          Tool invocation generated by a server-side tool.

          - `type: "code_execution_20250825"`

          - `tool_id: string`

            pattern: ^srvtoolu_[a-zA-Z0-9_]+$

        - `BetaServerToolCaller20260120 object`

          - `type: "code_execution_20260120"`

          - `tool_id: string`

            pattern: ^srvtoolu_[a-zA-Z0-9_]+$

      - `toolset_name: optional string or null`

        For a toolset member tool_use, the toolset family.

        minLength: 1, maxLength: 64, pattern: ^[a-zA-Z0-9_-]+$

    - `BetaServerToolUseBlock object`

      - `type: "server_tool_use"`

        default: server_tool_use

      - `id: string`

        pattern: ^srvtoolu_[a-zA-Z0-9_]+$

      - `input: map[unknown]`

      - `name: "advisor" or "web_search" or "web_fetch" or 5 more`

        - `"advisor"`

        - `"web_search"`

        - `"web_fetch"`

        - `"code_execution"`

        - `"bash_code_execution"`

        - `"text_editor_code_execution"`

        - `"tool_search_tool_regex"`

        - `"tool_search_tool_bm25"`

      - `caller: optional BetaDirectCaller or BetaServerToolCaller or BetaServerToolCaller20260120`

        - `BetaDirectCaller object`

          Tool invocation directly from the model.

        - `BetaServerToolCaller object`

          Tool invocation generated by a server-side tool.

        - `BetaServerToolCaller20260120 object`

    - `BetaWebSearchToolResultBlock object`

      - `type: "web_search_tool_result"`

        default: web_search_tool_result

      - `content: BetaWebSearchToolResultBlockContent`

        - `BetaWebSearchToolResultErrorObject object`

          - `type: "web_search_tool_result_error"`

            default: web_search_tool_result_error

          - `error_code: BetaWebSearchToolResultErrorCode`

            - `"invalid_tool_input"`

            - `"unavailable"`

            - `"max_uses_exceeded"`

            - `"too_many_requests"`

            - `"query_too_long"`

            - `"request_too_large"`

        - `array of BetaWebSearchResultBlock`

          - `type: "web_search_result"`

            default: web_search_result

          - `encrypted_content: string`

          - `page_age: string or null`

          - `title: string`

          - `url: string`

      - `tool_use_id: string`

        pattern: ^srvtoolu_[a-zA-Z0-9_]+$

      - `caller: optional BetaDirectCaller or BetaServerToolCaller or BetaServerToolCaller20260120`

        - `BetaDirectCaller object`

          Tool invocation directly from the model.

        - `BetaServerToolCaller object`

          Tool invocation generated by a server-side tool.

        - `BetaServerToolCaller20260120 object`

    - `BetaWebFetchToolResultBlock object`

      - `type: "web_fetch_tool_result"`

        default: web_fetch_tool_result

      - `content: BetaWebFetchToolResultErrorBlock or BetaWebFetchBlock`

        - `BetaWebFetchToolResultErrorBlock object`

          - `type: "web_fetch_tool_result_error"`

            default: web_fetch_tool_result_error

          - `error_code: BetaWebFetchToolResultErrorCode`

            - `"invalid_tool_input"`

            - `"url_too_long"`

            - `"url_not_allowed"`

            - `"url_not_in_prior_context"`

            - `"url_not_accessible"`

            - `"unsupported_content_type"`

            - `"too_many_requests"`

            - `"max_uses_exceeded"`

            - `"unavailable"`

            - `"content_too_large"`

        - `BetaWebFetchBlock object`

          - `type: "web_fetch_result"`

            default: web_fetch_result

          - `content: BetaDocumentBlock`

            - `type: "document"`

              default: document

            - `citations: BetaCitationConfig or null`

              Citation configuration for the document

              - `enabled: boolean`

                default: false

            - `source: BetaBase64PDFSource or BetaPlainTextSource`

              - `BetaBase64PDFSource object`

                - `type: "base64"`

                - `data: string`

                  format: byte

                - `media_type: "application/pdf"`

              - `BetaPlainTextSource object`

                - `type: "text"`

                - `data: string`

                - `media_type: "text/plain"`

            - `title: string or null`

              The title of the document

          - `retrieved_at: string or null`

            ISO 8601 timestamp when the content was retrieved

          - `url: string`

            Fetched content URL

      - `tool_use_id: string`

        pattern: ^srvtoolu_[a-zA-Z0-9_]+$

      - `caller: optional BetaDirectCaller or BetaServerToolCaller or BetaServerToolCaller20260120`

        - `BetaDirectCaller object`

          Tool invocation directly from the model.

        - `BetaServerToolCaller object`

          Tool invocation generated by a server-side tool.

        - `BetaServerToolCaller20260120 object`

    - `BetaAdvisorToolResultBlock object`

      - `type: "advisor_tool_result"`

        default: advisor_tool_result

      - `content: BetaAdvisorToolResultErrorObject or BetaAdvisorResultBlock or BetaAdvisorRedactedResultBlock`

        - `BetaAdvisorToolResultErrorObject object`

          - `type: "advisor_tool_result_error"`

            default: advisor_tool_result_error

          - `error_code: "max_uses_exceeded" or "prompt_too_long" or "too_many_requests" or 4 more`

            - `"max_uses_exceeded"`

            - `"prompt_too_long"`

            - `"too_many_requests"`

            - `"overloaded"`

            - `"unavailable"`

            - `"execution_time_exceeded"`

            - `"model_not_found"`

        - `BetaAdvisorResultBlock object`

          - `type: "advisor_result"`

            default: advisor_result

          - `stop_reason: string or null`

            The advisor sub-inference's stop reason (same values as the top-level message `stop_reason`). `max_tokens` indicates the advisor's output was truncated at the tool's `max_tokens` value or the advisor model's policy cap.

          - `text: string`

        - `BetaAdvisorRedactedResultBlock object`

          - `type: "advisor_redacted_result"`

            default: advisor_redacted_result

          - `encrypted_content: string`

            Opaque blob containing the advisor's output. Round-trip verbatim; do not inspect or modify.

          - `stop_reason: string or null`

            The advisor sub-inference's stop reason (same values as the top-level message `stop_reason`).

      - `tool_use_id: string`

        pattern: ^srvtoolu_[a-zA-Z0-9_]+$

    - `BetaCodeExecutionToolResultBlock object`

      - `type: "code_execution_tool_result"`

        default: code_execution_tool_result

      - `content: BetaCodeExecutionToolResultBlockContent`

        - `BetaCodeExecutionToolResultErrorObject object`

          - `type: "code_execution_tool_result_error"`

            default: code_execution_tool_result_error

          - `error_code: BetaCodeExecutionToolResultErrorCode`

            - `"invalid_tool_input"`

            - `"unavailable"`

            - `"too_many_requests"`

            - `"execution_time_exceeded"`

        - `BetaCodeExecutionResultBlock object`

          - `type: "code_execution_result"`

            default: code_execution_result

          - `content: array of BetaCodeExecutionOutputBlock`

            - `type: "code_execution_output"`

              default: code_execution_output

            - `file_id: string`

          - `return_code: number`

          - `stderr: string`

          - `stdout: string`

        - `BetaEncryptedCodeExecutionResultBlock object`

          The output and exit code of Python code that Claude ran with the code execution tool, with standard output in encrypted form.

          The API returns this block in place of `code_execution_result` when the code called the web search tool.

          See the [programmatic tool calling guide](https://platform.claude.com/docs/en/agents-and-tools/tool-use/programmatic-tool-calling?sdk=http) to learn more about programmatic tool calling.

          - `type: "encrypted_code_execution_result"`

            default: encrypted_code_execution_result

          - `content: array of BetaCodeExecutionOutputBlock`

            - `type: "code_execution_output"`

              default: code_execution_output

            - `file_id: string`

          - `encrypted_stdout: string`

          - `return_code: number`

          - `stderr: string`

      - `tool_use_id: string`

        pattern: ^srvtoolu_[a-zA-Z0-9_]+$

    - `BetaBashCodeExecutionToolResultBlock object`

      - `type: "bash_code_execution_tool_result"`

        default: bash_code_execution_tool_result

      - `content: BetaBashCodeExecutionToolResultErrorObject or BetaBashCodeExecutionResultBlock`

        - `BetaBashCodeExecutionToolResultErrorObject object`

          - `type: "bash_code_execution_tool_result_error"`

            default: bash_code_execution_tool_result_error

          - `error_code: "invalid_tool_input" or "unavailable" or "too_many_requests" or 2 more`

            - `"invalid_tool_input"`

            - `"unavailable"`

            - `"too_many_requests"`

            - `"execution_time_exceeded"`

            - `"output_file_too_large"`

        - `BetaBashCodeExecutionResultBlock object`

          - `type: "bash_code_execution_result"`

            default: bash_code_execution_result

          - `content: array of BetaBashCodeExecutionOutputBlock`

            - `type: "bash_code_execution_output"`

              default: bash_code_execution_output

            - `file_id: string`

          - `return_code: number`

          - `stderr: string`

          - `stdout: string`

      - `tool_use_id: string`

        pattern: ^srvtoolu_[a-zA-Z0-9_]+$

    - `BetaTextEditorCodeExecutionToolResultBlock object`

      - `type: "text_editor_code_execution_tool_result"`

        default: text_editor_code_execution_tool_result

      - `content: BetaTextEditorCodeExecutionToolResultErrorObject or BetaTextEditorCodeExecutionViewResultBlock or BetaTextEditorCodeExecutionCreateResultBlock or BetaTextEditorCodeExecutionStrReplaceResultBlock`

        - `BetaTextEditorCodeExecutionToolResultErrorObject object`

          - `type: "text_editor_code_execution_tool_result_error"`

            default: text_editor_code_execution_tool_result_error

          - `error_code: "invalid_tool_input" or "unavailable" or "too_many_requests" or 2 more`

            - `"invalid_tool_input"`

            - `"unavailable"`

            - `"too_many_requests"`

            - `"execution_time_exceeded"`

            - `"file_not_found"`

          - `error_message: string or null`

        - `BetaTextEditorCodeExecutionViewResultBlock object`

          - `type: "text_editor_code_execution_view_result"`

            default: text_editor_code_execution_view_result

          - `content: string`

          - `file_type: "text" or "image" or "pdf"`

            - `"text"`

            - `"image"`

            - `"pdf"`

          - `num_lines: number or null`

          - `start_line: number or null`

          - `total_lines: number or null`

        - `BetaTextEditorCodeExecutionCreateResultBlock object`

          - `type: "text_editor_code_execution_create_result"`

            default: text_editor_code_execution_create_result

          - `is_file_update: boolean`

        - `BetaTextEditorCodeExecutionStrReplaceResultBlock object`

          - `type: "text_editor_code_execution_str_replace_result"`

            default: text_editor_code_execution_str_replace_result

          - `lines: array of string or null`

          - `new_lines: number or null`

          - `new_start: number or null`

          - `old_lines: number or null`

          - `old_start: number or null`

      - `tool_use_id: string`

        pattern: ^srvtoolu_[a-zA-Z0-9_]+$

    - `BetaToolSearchToolResultBlock object`

      - `type: "tool_search_tool_result"`

        default: tool_search_tool_result

      - `content: BetaToolSearchToolResultErrorObject or BetaToolSearchToolSearchResultBlock`

        - `BetaToolSearchToolResultErrorObject object`

          - `type: "tool_search_tool_result_error"`

            default: tool_search_tool_result_error

          - `error_code: "invalid_tool_input" or "unavailable" or "too_many_requests" or "execution_time_exceeded"`

            - `"invalid_tool_input"`

            - `"unavailable"`

            - `"too_many_requests"`

            - `"execution_time_exceeded"`

          - `error_message: string or null`

        - `BetaToolSearchToolSearchResultBlock object`

          - `type: "tool_search_tool_search_result"`

            default: tool_search_tool_search_result

          - `tool_references: array of BetaToolReferenceBlock`

            - `type: "tool_reference"`

              default: tool_reference

            - `tool_name: string`

              minLength: 1, maxLength: 256, pattern: ^[a-zA-Z0-9_-]{1,256}$

      - `tool_use_id: string`

        pattern: ^srvtoolu_[a-zA-Z0-9_]+$

    - `BetaMCPToolUseBlock object`

      - `type: "mcp_tool_use"`

        default: mcp_tool_use

      - `id: string`

        pattern: ^[a-zA-Z0-9_-]+$

      - `input: map[unknown]`

      - `name: string`

        The name of the MCP tool

      - `server_name: string`

        The name of the MCP server

    - `BetaMCPToolResultBlock object`

      - `type: "mcp_tool_result"`

        default: mcp_tool_result

      - `content: string or array of BetaMCPToolResultContent`

        - `string`

        - `BetaMCPToolResultBlockContent = array of BetaMCPToolResultContent`

          - `BetaTextBlock object`

          - `BetaMCPToolResultImageBlock object`

            An image that an MCP tool returned. A `text` block takes the place of an image that is left out.

            - `type: "image"`

              default: image

            - `source: BetaBase64ImageSource`

              The image's media type and base64 data.

              - `BetaBase64ImageSource object`

                - `type: "base64"`

                - `data: string`

                  format: byte

                - `media_type: "image/jpeg" or "image/png" or "image/gif" or "image/webp"`

                  - `"image/jpeg"`

                  - `"image/png"`

                  - `"image/gif"`

                  - `"image/webp"`

      - `is_error: boolean`

        default: false

      - `tool_use_id: string`

        pattern: ^[a-zA-Z0-9_-]+$

    - `BetaContainerUploadBlock object`

      Response model for a file uploaded to the container.

      - `type: "container_upload"`

        default: container_upload

      - `file_id: string`

    - `BetaCompactionBlock object`

      A summary that stands in for the messages it summarizes.

      A block that carries a `signature` (the compact-2026-09-04 beta) never has
      null content. A block without a `signature` has null content when no
      summary was produced. A block with null content can be sent back as
      returned, and the server ignores it.

      - `type: "compaction"`

        default: compaction

      - `content: string or null`

        The summary text, or null when no summary was produced. Never null on a block that carries a `signature`.

      - `encrypted_content: string or null`

        Opaque metadata from prior compaction, to be round-tripped verbatim

      - `signature: optional string or null`

        Signature over the summary, to be sent back with the block verbatim

      - `tool_changes: optional array of BetaResponseToolAdditionBlock or BetaResponseToolRemovalBlock or null`

        Under compact-2026-09-04, the `tool_addition` and `tool_removal` blocks that take the request's `tools` to the tool set in effect when the summarized messages end. Absent, never `[]`, when those messages held no tool block or the server did not record the changes. The request's `tools` then apply after the summary, and a caller that still needs the changes sends them itself in a `role: "system"` message after the block. Send the block back unchanged. `null` and `[]` sent back mean absent.

        - `BetaResponseToolAdditionBlock object`

          An entry of a `compaction` block's `tool_changes`: a tool the
          compacted range made available, as a reference to a `tools` entry or
          MCP toolset, or as the tool definition in effect at the end of the
          range, by value. Send it back unchanged.

          - `type: "tool_addition"`

            default: tool_addition

          - `tool: BetaResponseToolChangeToolReference or BetaResponseToolChangeMCPToolReference or BetaResponseToolChangeMCPToolsetReference or BetaToolChangeToolDefinition`

            The tool made available: a reference to a `tools` entry or MCP toolset, or a `tool_definition` carrying the definition by value.

            - `BetaResponseToolChangeToolReference object`

              Reference to a single tool, by the name the model uses to call it, as
              a `compaction` block's `tool_changes` entry reports it: a tool
              declared in `tools` or defined by an earlier `tool_addition` block.
              Send it back unchanged with the block.

              - `type: "tool_reference"`

                default: tool_reference

              - `name: string`

            - `BetaResponseToolChangeMCPToolReference object`

              Reference to a single MCP tool, by its server and its name on that
              server, as a `compaction` block's `tool_changes` entry reports it.
              Send it back unchanged with the block.

              - `type: "mcp_tool_reference"`

                default: mcp_tool_reference

              - `name: string`

              - `server_name: string`

            - `BetaResponseToolChangeMCPToolsetReference object`

              Reference to every tool in the named MCP server's toolset, as a
              `compaction` block's `tool_changes` entry reports it. Send it back
              unchanged with the block.

              - `type: "mcp_toolset_reference"`

                default: mcp_toolset_reference

              - `server_name: string`

            - `BetaToolChangeToolDefinition object`

              A tool defined by value, as a `compaction` block's `tool_changes` entry
              reports it: `definition` is the tool's definition as it was sent, in the
              form of a `tools` entry, without `cache_control`. Send it back unchanged
              with the block.

              - `type: "tool_definition"`

                default: tool_definition

              - `definition: BetaResponseToolUnion`

                - `BetaResponseTool object`

                  A custom tool definition, as sent.

                  - `type: optional "custom" or null`

                  - `input_schema: BetaResponseToolInputSchema`

                    [JSON schema](https://json-schema.org/draft/2020-12) for this tool's input.

                    This defines the shape of the `input` that your tool accepts and that the model will produce.

                    - `type: "object"`

                    - `properties: optional map[unknown] or null`

                    - `required: optional array of string or null`

                  - `name: string`

                    Name of the tool.

                    This is how the tool will be called by the model and in `tool_use` blocks.

                    minLength: 1, maxLength: 128, pattern: ^[a-zA-Z0-9_-]{1,128}$

                  - `allowed_callers: optional array of "direct" or "code_execution_20250825" or "code_execution_20260120" or "code_execution_20260521"`

                    - `"direct"`

                    - `"code_execution_20250825"`

                    - `"code_execution_20260120"`

                    - `"code_execution_20260521"`

                  - `defer_loading: optional boolean`

                    If true, tool will not be included in initial system prompt. Only loaded when returned via tool_reference from tool search.

                  - `description: optional string`

                    Description of what this tool does.

                    Tool descriptions should be as detailed as possible. The more information that the model has about what the tool is and how to use it, the better it will perform. You can use natural language descriptions to reinforce important aspects of the tool input JSON schema.

                  - `eager_input_streaming: optional boolean or null`

                    Enable eager input streaming for this tool. When true, tool input parameters will be streamed incrementally as they are generated, and types will be inferred on-the-fly rather than buffering the full JSON output. When false, streaming is disabled for this tool even if the fine-grained-tool-streaming beta is active. When null (default), uses the default behavior based on beta headers.

                  - `input_examples: optional array of map[unknown]`

                  - `strict: optional boolean`

                    When true, guarantees schema validation on tool names and inputs

                - `BetaToolBash20241022 object`

                  - `type: "bash_20241022"`

                  - `name: "bash"`

                    Name of the tool.

                    This is how the tool will be called by the model and in `tool_use` blocks.

                  - `allowed_callers: optional array of "direct" or "code_execution_20250825" or "code_execution_20260120" or "code_execution_20260521"`

                    - `"direct"`

                    - `"code_execution_20250825"`

                    - `"code_execution_20260120"`

                    - `"code_execution_20260521"`

                  - `cache_control: optional BetaCacheControlEphemeral or null`

                    Create a cache control breakpoint at this content block.

                    - `type: "ephemeral"`

                    - `ttl: optional "5m" or "1h"`

                      The time-to-live for the cache control breakpoint.

                      This may be one the following values:

                      - `5m`: 5 minutes
                      - `1h`: 1 hour

                      Defaults to `5m`. See [prompt caching pricing](https://platform.claude.com/docs/en/build-with-claude/prompt-caching?sdk=http) for details.

                      - `"5m"`

                      - `"1h"`

                  - `defer_loading: optional boolean`

                    If true, tool will not be included in initial system prompt. Only loaded when returned via tool_reference from tool search.

                  - `input_examples: optional array of map[unknown]`

                  - `strict: optional boolean`

                    When true, guarantees schema validation on tool names and inputs

                - `BetaToolBash20250124 object`

                  - `type: "bash_20250124"`

                  - `name: "bash"`

                    Name of the tool.

                    This is how the tool will be called by the model and in `tool_use` blocks.

                  - `allowed_callers: optional array of "direct" or "code_execution_20250825" or "code_execution_20260120" or "code_execution_20260521"`

                    - `"direct"`

                    - `"code_execution_20250825"`

                    - `"code_execution_20260120"`

                    - `"code_execution_20260521"`

                  - `cache_control: optional BetaCacheControlEphemeral or null`

                    Create a cache control breakpoint at this content block.

                  - `defer_loading: optional boolean`

                    If true, tool will not be included in initial system prompt. Only loaded when returned via tool_reference from tool search.

                  - `input_examples: optional array of map[unknown]`

                  - `strict: optional boolean`

                    When true, guarantees schema validation on tool names and inputs

                - `BetaCodeExecutionTool20250522 object`

                  - `type: "code_execution_20250522"`

                  - `name: "code_execution"`

                    Name of the tool.

                    This is how the tool will be called by the model and in `tool_use` blocks.

                  - `allowed_callers: optional array of "direct" or "code_execution_20250825" or "code_execution_20260120" or "code_execution_20260521"`

                    - `"direct"`

                    - `"code_execution_20250825"`

                    - `"code_execution_20260120"`

                    - `"code_execution_20260521"`

                  - `cache_control: optional BetaCacheControlEphemeral or null`

                    Create a cache control breakpoint at this content block.

                  - `defer_loading: optional boolean`

                    If true, tool will not be included in initial system prompt. Only loaded when returned via tool_reference from tool search.

                  - `strict: optional boolean`

                    When true, guarantees schema validation on tool names and inputs

                - `BetaCodeExecutionTool20250825 object`

                  - `type: "code_execution_20250825"`

                  - `name: "code_execution"`

                    Name of the tool.

                    This is how the tool will be called by the model and in `tool_use` blocks.

                  - `allowed_callers: optional array of "direct" or "code_execution_20250825" or "code_execution_20260120" or "code_execution_20260521"`

                    - `"direct"`

                    - `"code_execution_20250825"`

                    - `"code_execution_20260120"`

                    - `"code_execution_20260521"`

                  - `cache_control: optional BetaCacheControlEphemeral or null`

                    Create a cache control breakpoint at this content block.

                  - `defer_loading: optional boolean`

                    If true, tool will not be included in initial system prompt. Only loaded when returned via tool_reference from tool search.

                  - `strict: optional boolean`

                    When true, guarantees schema validation on tool names and inputs

                - `BetaCodeExecutionTool20260120 object`

                  A `tools` entry for the code execution tool, version `code_execution_20260120`. It adds REPL state persistence to version `code_execution_20250825`.

                  REPL state persistence applies with programmatic tool calling. With it, the Python interpreter state, such as variable bindings, persists across requests that reuse the container.

                  See the [code execution tool guide](https://platform.claude.com/docs/en/agents-and-tools/tool-use/code-execution-tool?sdk=http#tool-versions) to learn what each tool version adds.

                  - `type: "code_execution_20260120"`

                  - `name: "code_execution"`

                    Name of the tool.

                    This is how the tool will be called by the model and in `tool_use` blocks.

                  - `allowed_callers: optional array of "direct" or "code_execution_20250825" or "code_execution_20260120" or "code_execution_20260521"`

                    - `"direct"`

                    - `"code_execution_20250825"`

                    - `"code_execution_20260120"`

                    - `"code_execution_20260521"`

                  - `cache_control: optional BetaCacheControlEphemeral or null`

                    Create a cache control breakpoint at this content block.

                  - `defer_loading: optional boolean`

                    If true, tool will not be included in initial system prompt. Only loaded when returned via tool_reference from tool search.

                  - `strict: optional boolean`

                    When true, guarantees schema validation on tool names and inputs

                - `BetaCodeExecutionTool20260521 object`

                  Code execution tool with REPL state persistence.

                  - `type: "code_execution_20260521"`

                  - `name: "code_execution"`

                    Name of the tool.

                    This is how the tool will be called by the model and in `tool_use` blocks.

                  - `allowed_callers: optional array of "direct" or "code_execution_20250825" or "code_execution_20260120" or "code_execution_20260521"`

                    - `"direct"`

                    - `"code_execution_20250825"`

                    - `"code_execution_20260120"`

                    - `"code_execution_20260521"`

                  - `cache_control: optional BetaCacheControlEphemeral or null`

                    Create a cache control breakpoint at this content block.

                  - `defer_loading: optional boolean`

                    If true, tool will not be included in initial system prompt. Only loaded when returned via tool_reference from tool search.

                  - `strict: optional boolean`

                    When true, guarantees schema validation on tool names and inputs

                - `BetaBrowserToolset20260801 object`

                  The browser toolset: a single `tools[]` entry (carrying no
                  `name`) that declares the browser tool family. The model is served
                  the family's tool with any members disabled via `configs` removed
                  from its schema.

                  - `type: "browser_toolset_20260801"`

                  - `cache_control: optional BetaCacheControlEphemeral or null`

                    Create a cache control breakpoint at this content block.

                  - `configs: optional BetaBrowserToolsetConfigs or null`

                    Sparse per-member overrides, keyed by member name. Absent, null, and {} are equivalent; a member's defaults apply wherever its key is absent.

                    - `type: optional BetaBrowserTypeConfig or null`

                      `type`'s config overrides.

                      - `defer_loading: optional boolean or null`

                        Defer loading for this member. Must resolve to the same value on every enabled member of the toolset.

                      - `enabled: optional boolean or null`

                        Whether this member is offered to the model. Default is per member, per the toolset's documentation. A member whose enabled resolves false is withheld from the served schema.

                    - `close_tab: optional BetaBrowserCloseTabConfig or null`

                      `close_tab`'s config overrides.

                      - `defer_loading: optional boolean or null`

                        Defer loading for this member. Must resolve to the same value on every enabled member of the toolset.

                      - `enabled: optional boolean or null`

                        Whether this member is offered to the model. Default is per member, per the toolset's documentation. A member whose enabled resolves false is withheld from the served schema.

                    - `double_click: optional BetaBrowserDoubleClickConfig or null`

                      `double_click`'s config overrides.

                      - `defer_loading: optional boolean or null`

                        Defer loading for this member. Must resolve to the same value on every enabled member of the toolset.

                      - `enabled: optional boolean or null`

                        Whether this member is offered to the model. Default is per member, per the toolset's documentation. A member whose enabled resolves false is withheld from the served schema.

                    - `file_upload: optional BetaBrowserFileUploadConfig or null`

                      `file_upload`'s config overrides.

                      - `defer_loading: optional boolean or null`

                        Defer loading for this member. Must resolve to the same value on every enabled member of the toolset.

                      - `enabled: optional boolean or null`

                        Whether this member is offered to the model. Default is per member, per the toolset's documentation. A member whose enabled resolves false is withheld from the served schema.

                    - `find: optional BetaBrowserFindConfig or null`

                      `find`'s config overrides.

                      - `defer_loading: optional boolean or null`

                        Defer loading for this member. Must resolve to the same value on every enabled member of the toolset.

                      - `enabled: optional boolean or null`

                        Whether this member is offered to the model. Default is per member, per the toolset's documentation. A member whose enabled resolves false is withheld from the served schema.

                    - `form_input: optional BetaBrowserFormInputConfig or null`

                      `form_input`'s config overrides.

                      - `defer_loading: optional boolean or null`

                        Defer loading for this member. Must resolve to the same value on every enabled member of the toolset.

                      - `enabled: optional boolean or null`

                        Whether this member is offered to the model. Default is per member, per the toolset's documentation. A member whose enabled resolves false is withheld from the served schema.

                    - `get_page_text: optional BetaBrowserGetPageTextConfig or null`

                      `get_page_text`'s config overrides.

                      - `defer_loading: optional boolean or null`

                        Defer loading for this member. Must resolve to the same value on every enabled member of the toolset.

                      - `enabled: optional boolean or null`

                        Whether this member is offered to the model. Default is per member, per the toolset's documentation. A member whose enabled resolves false is withheld from the served schema.

                    - `hold_key: optional BetaBrowserHoldKeyConfig or null`

                      `hold_key`'s config overrides.

                      - `defer_loading: optional boolean or null`

                        Defer loading for this member. Must resolve to the same value on every enabled member of the toolset.

                      - `enabled: optional boolean or null`

                        Whether this member is offered to the model. Default is per member, per the toolset's documentation. A member whose enabled resolves false is withheld from the served schema.

                    - `hover: optional BetaBrowserHoverConfig or null`

                      `hover`'s config overrides.

                      - `defer_loading: optional boolean or null`

                        Defer loading for this member. Must resolve to the same value on every enabled member of the toolset.

                      - `enabled: optional boolean or null`

                        Whether this member is offered to the model. Default is per member, per the toolset's documentation. A member whose enabled resolves false is withheld from the served schema.

                    - `javascript_exec: optional BetaBrowserJavaScriptExecConfig or null`

                      `javascript_exec`'s config overrides.

                      - `defer_loading: optional boolean or null`

                        Defer loading for this member. Must resolve to the same value on every enabled member of the toolset.

                      - `enabled: optional boolean or null`

                        Whether this member is offered to the model. Default is per member, per the toolset's documentation. A member whose enabled resolves false is withheld from the served schema.

                    - `key: optional BetaBrowserKeyConfig or null`

                      `key`'s config overrides.

                      - `defer_loading: optional boolean or null`

                        Defer loading for this member. Must resolve to the same value on every enabled member of the toolset.

                      - `enabled: optional boolean or null`

                        Whether this member is offered to the model. Default is per member, per the toolset's documentation. A member whose enabled resolves false is withheld from the served schema.

                    - `left_click: optional BetaBrowserLeftClickConfig or null`

                      `left_click`'s config overrides.

                      - `defer_loading: optional boolean or null`

                        Defer loading for this member. Must resolve to the same value on every enabled member of the toolset.

                      - `enabled: optional boolean or null`

                        Whether this member is offered to the model. Default is per member, per the toolset's documentation. A member whose enabled resolves false is withheld from the served schema.

                    - `left_click_drag: optional BetaBrowserLeftClickDragConfig or null`

                      `left_click_drag`'s config overrides.

                      - `defer_loading: optional boolean or null`

                        Defer loading for this member. Must resolve to the same value on every enabled member of the toolset.

                      - `enabled: optional boolean or null`

                        Whether this member is offered to the model. Default is per member, per the toolset's documentation. A member whose enabled resolves false is withheld from the served schema.

                    - `left_mouse_down: optional BetaBrowserLeftMouseDownConfig or null`

                      `left_mouse_down`'s config overrides.

                      - `defer_loading: optional boolean or null`

                        Defer loading for this member. Must resolve to the same value on every enabled member of the toolset.

                      - `enabled: optional boolean or null`

                        Whether this member is offered to the model. Default is per member, per the toolset's documentation. A member whose enabled resolves false is withheld from the served schema.

                    - `left_mouse_up: optional BetaBrowserLeftMouseUpConfig or null`

                      `left_mouse_up`'s config overrides.

                      - `defer_loading: optional boolean or null`

                        Defer loading for this member. Must resolve to the same value on every enabled member of the toolset.

                      - `enabled: optional boolean or null`

                        Whether this member is offered to the model. Default is per member, per the toolset's documentation. A member whose enabled resolves false is withheld from the served schema.

                    - `list_tabs: optional BetaBrowserListTabsConfig or null`

                      `list_tabs`'s config overrides.

                      - `defer_loading: optional boolean or null`

                        Defer loading for this member. Must resolve to the same value on every enabled member of the toolset.

                      - `enabled: optional boolean or null`

                        Whether this member is offered to the model. Default is per member, per the toolset's documentation. A member whose enabled resolves false is withheld from the served schema.

                    - `middle_click: optional BetaBrowserMiddleClickConfig or null`

                      `middle_click`'s config overrides.

                      - `defer_loading: optional boolean or null`

                        Defer loading for this member. Must resolve to the same value on every enabled member of the toolset.

                      - `enabled: optional boolean or null`

                        Whether this member is offered to the model. Default is per member, per the toolset's documentation. A member whose enabled resolves false is withheld from the served schema.

                    - `mouse_move: optional BetaBrowserMouseMoveConfig or null`

                      `mouse_move`'s config overrides.

                      - `defer_loading: optional boolean or null`

                        Defer loading for this member. Must resolve to the same value on every enabled member of the toolset.

                      - `enabled: optional boolean or null`

                        Whether this member is offered to the model. Default is per member, per the toolset's documentation. A member whose enabled resolves false is withheld from the served schema.

                    - `navigate: optional BetaBrowserNavigateConfig or null`

                      `navigate`'s config overrides.

                      - `defer_loading: optional boolean or null`

                        Defer loading for this member. Must resolve to the same value on every enabled member of the toolset.

                      - `enabled: optional boolean or null`

                        Whether this member is offered to the model. Default is per member, per the toolset's documentation. A member whose enabled resolves false is withheld from the served schema.

                    - `new_tab: optional BetaBrowserNewTabConfig or null`

                      `new_tab`'s config overrides.

                      - `defer_loading: optional boolean or null`

                        Defer loading for this member. Must resolve to the same value on every enabled member of the toolset.

                      - `enabled: optional boolean or null`

                        Whether this member is offered to the model. Default is per member, per the toolset's documentation. A member whose enabled resolves false is withheld from the served schema.

                    - `read_console: optional BetaBrowserReadConsoleConfig or null`

                      `read_console`'s config overrides.

                      - `defer_loading: optional boolean or null`

                        Defer loading for this member. Must resolve to the same value on every enabled member of the toolset.

                      - `enabled: optional boolean or null`

                        Whether this member is offered to the model. Default is per member, per the toolset's documentation. A member whose enabled resolves false is withheld from the served schema.

                    - `read_network: optional BetaBrowserReadNetworkConfig or null`

                      `read_network`'s config overrides.

                      - `defer_loading: optional boolean or null`

                        Defer loading for this member. Must resolve to the same value on every enabled member of the toolset.

                      - `enabled: optional boolean or null`

                        Whether this member is offered to the model. Default is per member, per the toolset's documentation. A member whose enabled resolves false is withheld from the served schema.

                    - `read_page: optional BetaBrowserReadPageConfig or null`

                      `read_page`'s config overrides.

                      - `defer_loading: optional boolean or null`

                        Defer loading for this member. Must resolve to the same value on every enabled member of the toolset.

                      - `enabled: optional boolean or null`

                        Whether this member is offered to the model. Default is per member, per the toolset's documentation. A member whose enabled resolves false is withheld from the served schema.

                    - `right_click: optional BetaBrowserRightClickConfig or null`

                      `right_click`'s config overrides.

                      - `defer_loading: optional boolean or null`

                        Defer loading for this member. Must resolve to the same value on every enabled member of the toolset.

                      - `enabled: optional boolean or null`

                        Whether this member is offered to the model. Default is per member, per the toolset's documentation. A member whose enabled resolves false is withheld from the served schema.

                    - `screenshot: optional BetaBrowserScreenshotConfig or null`

                      `screenshot`'s config overrides.

                      - `defer_loading: optional boolean or null`

                        Defer loading for this member. Must resolve to the same value on every enabled member of the toolset.

                      - `enabled: optional boolean or null`

                        Whether this member is offered to the model. Default is per member, per the toolset's documentation. A member whose enabled resolves false is withheld from the served schema.

                    - `scroll: optional BetaBrowserScrollConfig or null`

                      `scroll`'s config overrides.

                      - `defer_loading: optional boolean or null`

                        Defer loading for this member. Must resolve to the same value on every enabled member of the toolset.

                      - `enabled: optional boolean or null`

                        Whether this member is offered to the model. Default is per member, per the toolset's documentation. A member whose enabled resolves false is withheld from the served schema.

                    - `scroll_to: optional BetaBrowserScrollToConfig or null`

                      `scroll_to`'s config overrides.

                      - `defer_loading: optional boolean or null`

                        Defer loading for this member. Must resolve to the same value on every enabled member of the toolset.

                      - `enabled: optional boolean or null`

                        Whether this member is offered to the model. Default is per member, per the toolset's documentation. A member whose enabled resolves false is withheld from the served schema.

                    - `switch_tab: optional BetaBrowserSwitchTabConfig or null`

                      `switch_tab`'s config overrides.

                      - `defer_loading: optional boolean or null`

                        Defer loading for this member. Must resolve to the same value on every enabled member of the toolset.

                      - `enabled: optional boolean or null`

                        Whether this member is offered to the model. Default is per member, per the toolset's documentation. A member whose enabled resolves false is withheld from the served schema.

                    - `triple_click: optional BetaBrowserTripleClickConfig or null`

                      `triple_click`'s config overrides.

                      - `defer_loading: optional boolean or null`

                        Defer loading for this member. Must resolve to the same value on every enabled member of the toolset.

                      - `enabled: optional boolean or null`

                        Whether this member is offered to the model. Default is per member, per the toolset's documentation. A member whose enabled resolves false is withheld from the served schema.

                    - `wait: optional BetaBrowserWaitConfig or null`

                      `wait`'s config overrides.

                      - `defer_loading: optional boolean or null`

                        Defer loading for this member. Must resolve to the same value on every enabled member of the toolset.

                      - `enabled: optional boolean or null`

                        Whether this member is offered to the model. Default is per member, per the toolset's documentation. A member whose enabled resolves false is withheld from the served schema.

                    - `zoom: optional BetaBrowserZoomConfig or null`

                      `zoom`'s config overrides.

                      - `defer_loading: optional boolean or null`

                        Defer loading for this member. Must resolve to the same value on every enabled member of the toolset.

                      - `enabled: optional boolean or null`

                        Whether this member is offered to the model. Default is per member, per the toolset's documentation. A member whose enabled resolves false is withheld from the served schema.

                - `BetaToolComputerUse20241022 object`

                  - `type: "computer_20241022"`

                  - `display_height_px: number`

                    The height of the display in pixels.

                    minimum: 1

                  - `display_width_px: number`

                    The width of the display in pixels.

                    minimum: 1

                  - `name: "computer"`

                    Name of the tool.

                    This is how the tool will be called by the model and in `tool_use` blocks.

                  - `allowed_callers: optional array of "direct" or "code_execution_20250825" or "code_execution_20260120" or "code_execution_20260521"`

                    - `"direct"`

                    - `"code_execution_20250825"`

                    - `"code_execution_20260120"`

                    - `"code_execution_20260521"`

                  - `cache_control: optional BetaCacheControlEphemeral or null`

                    Create a cache control breakpoint at this content block.

                  - `defer_loading: optional boolean`

                    If true, tool will not be included in initial system prompt. Only loaded when returned via tool_reference from tool search.

                  - `display_number: optional number or null`

                    The X11 display number (e.g. 0, 1) for the display.

                    minimum: 0

                  - `input_examples: optional array of map[unknown]`

                  - `strict: optional boolean`

                    When true, guarantees schema validation on tool names and inputs

                - `BetaMemoryTool20250818 object`

                  - `type: "memory_20250818"`

                  - `name: "memory"`

                    Name of the tool.

                    This is how the tool will be called by the model and in `tool_use` blocks.

                  - `allowed_callers: optional array of "direct" or "code_execution_20250825" or "code_execution_20260120" or "code_execution_20260521"`

                    - `"direct"`

                    - `"code_execution_20250825"`

                    - `"code_execution_20260120"`

                    - `"code_execution_20260521"`

                  - `cache_control: optional BetaCacheControlEphemeral or null`

                    Create a cache control breakpoint at this content block.

                  - `defer_loading: optional boolean`

                    If true, tool will not be included in initial system prompt. Only loaded when returned via tool_reference from tool search.

                  - `input_examples: optional array of map[unknown]`

                  - `strict: optional boolean`

                    When true, guarantees schema validation on tool names and inputs

                - `BetaToolComputerUse20250124 object`

                  - `type: "computer_20250124"`

                  - `display_height_px: number`

                    The height of the display in pixels.

                    minimum: 1

                  - `display_width_px: number`

                    The width of the display in pixels.

                    minimum: 1

                  - `name: "computer"`

                    Name of the tool.

                    This is how the tool will be called by the model and in `tool_use` blocks.

                  - `allowed_callers: optional array of "direct" or "code_execution_20250825" or "code_execution_20260120" or "code_execution_20260521"`

                    - `"direct"`

                    - `"code_execution_20250825"`

                    - `"code_execution_20260120"`

                    - `"code_execution_20260521"`

                  - `cache_control: optional BetaCacheControlEphemeral or null`

                    Create a cache control breakpoint at this content block.

                  - `defer_loading: optional boolean`

                    If true, tool will not be included in initial system prompt. Only loaded when returned via tool_reference from tool search.

                  - `display_number: optional number or null`

                    The X11 display number (e.g. 0, 1) for the display.

                    minimum: 0

                  - `input_examples: optional array of map[unknown]`

                  - `strict: optional boolean`

                    When true, guarantees schema validation on tool names and inputs

                - `BetaToolTextEditor20241022 object`

                  - `type: "text_editor_20241022"`

                  - `name: "str_replace_editor"`

                    Name of the tool.

                    This is how the tool will be called by the model and in `tool_use` blocks.

                  - `allowed_callers: optional array of "direct" or "code_execution_20250825" or "code_execution_20260120" or "code_execution_20260521"`

                    - `"direct"`

                    - `"code_execution_20250825"`

                    - `"code_execution_20260120"`

                    - `"code_execution_20260521"`

                  - `cache_control: optional BetaCacheControlEphemeral or null`

                    Create a cache control breakpoint at this content block.

                  - `defer_loading: optional boolean`

                    If true, tool will not be included in initial system prompt. Only loaded when returned via tool_reference from tool search.

                  - `input_examples: optional array of map[unknown]`

                  - `strict: optional boolean`

                    When true, guarantees schema validation on tool names and inputs

                - `BetaToolComputerUse20251124 object`

                  - `type: "computer_20251124"`

                  - `display_height_px: number`

                    The height of the display in pixels.

                    minimum: 1

                  - `display_width_px: number`

                    The width of the display in pixels.

                    minimum: 1

                  - `name: "computer"`

                    Name of the tool.

                    This is how the tool will be called by the model and in `tool_use` blocks.

                  - `allowed_callers: optional array of "direct" or "code_execution_20250825" or "code_execution_20260120" or "code_execution_20260521"`

                    - `"direct"`

                    - `"code_execution_20250825"`

                    - `"code_execution_20260120"`

                    - `"code_execution_20260521"`

                  - `cache_control: optional BetaCacheControlEphemeral or null`

                    Create a cache control breakpoint at this content block.

                  - `defer_loading: optional boolean`

                    If true, tool will not be included in initial system prompt. Only loaded when returned via tool_reference from tool search.

                  - `display_number: optional number or null`

                    The X11 display number (e.g. 0, 1) for the display.

                    minimum: 0

                  - `enable_zoom: optional boolean`

                    Whether to enable an action to take a zoomed-in screenshot of the screen.

                  - `input_examples: optional array of map[unknown]`

                  - `strict: optional boolean`

                    When true, guarantees schema validation on tool names and inputs

                - `BetaComputerToolset20260801 object`

                  The computer toolset: a single `tools[]` entry (carrying no
                  `name`) that declares the computer tool family. The model is
                  served the family's tool with any members disabled via `configs`
                  removed from its schema. Every member is enabled by default, zoom
                  included. The single-tool options `display_number` and
                  `enable_zoom` are not fields of a toolset entry — it carries only
                  `type`, `configs`, and `cache_control`; zoom is controlled
                  via `configs.zoom.enabled`.

                  - `type: "computer_toolset_20260801"`

                  - `cache_control: optional BetaCacheControlEphemeral or null`

                    Create a cache control breakpoint at this content block.

                  - `configs: optional BetaComputerToolsetConfigs or null`

                    Sparse per-member overrides, keyed by member name. Absent, null, and {} are equivalent; a member's defaults apply wherever its key is absent.

                    - `type: optional BetaComputerTypeConfig or null`

                      `type`'s config overrides.

                      - `defer_loading: optional boolean or null`

                        Defer loading for this member. Must resolve to the same value on every enabled member of the toolset.

                      - `enabled: optional boolean or null`

                        Whether this member is offered to the model. Default is per member, per the toolset's documentation. A member whose enabled resolves false is withheld from the served schema.

                    - `cursor_position: optional BetaComputerCursorPositionConfig or null`

                      `cursor_position`'s config overrides.

                      - `defer_loading: optional boolean or null`

                        Defer loading for this member. Must resolve to the same value on every enabled member of the toolset.

                      - `enabled: optional boolean or null`

                        Whether this member is offered to the model. Default is per member, per the toolset's documentation. A member whose enabled resolves false is withheld from the served schema.

                    - `double_click: optional BetaComputerDoubleClickConfig or null`

                      `double_click`'s config overrides.

                      - `defer_loading: optional boolean or null`

                        Defer loading for this member. Must resolve to the same value on every enabled member of the toolset.

                      - `enabled: optional boolean or null`

                        Whether this member is offered to the model. Default is per member, per the toolset's documentation. A member whose enabled resolves false is withheld from the served schema.

                    - `hold_key: optional BetaComputerHoldKeyConfig or null`

                      `hold_key`'s config overrides.

                      - `defer_loading: optional boolean or null`

                        Defer loading for this member. Must resolve to the same value on every enabled member of the toolset.

                      - `enabled: optional boolean or null`

                        Whether this member is offered to the model. Default is per member, per the toolset's documentation. A member whose enabled resolves false is withheld from the served schema.

                    - `key: optional BetaComputerKeyConfig or null`

                      `key`'s config overrides.

                      - `defer_loading: optional boolean or null`

                        Defer loading for this member. Must resolve to the same value on every enabled member of the toolset.

                      - `enabled: optional boolean or null`

                        Whether this member is offered to the model. Default is per member, per the toolset's documentation. A member whose enabled resolves false is withheld from the served schema.

                    - `left_click: optional BetaComputerLeftClickConfig or null`

                      `left_click`'s config overrides.

                      - `defer_loading: optional boolean or null`

                        Defer loading for this member. Must resolve to the same value on every enabled member of the toolset.

                      - `enabled: optional boolean or null`

                        Whether this member is offered to the model. Default is per member, per the toolset's documentation. A member whose enabled resolves false is withheld from the served schema.

                    - `left_click_drag: optional BetaComputerLeftClickDragConfig or null`

                      `left_click_drag`'s config overrides.

                      - `defer_loading: optional boolean or null`

                        Defer loading for this member. Must resolve to the same value on every enabled member of the toolset.

                      - `enabled: optional boolean or null`

                        Whether this member is offered to the model. Default is per member, per the toolset's documentation. A member whose enabled resolves false is withheld from the served schema.

                    - `left_mouse_down: optional BetaComputerLeftMouseDownConfig or null`

                      `left_mouse_down`'s config overrides.

                      - `defer_loading: optional boolean or null`

                        Defer loading for this member. Must resolve to the same value on every enabled member of the toolset.

                      - `enabled: optional boolean or null`

                        Whether this member is offered to the model. Default is per member, per the toolset's documentation. A member whose enabled resolves false is withheld from the served schema.

                    - `left_mouse_up: optional BetaComputerLeftMouseUpConfig or null`

                      `left_mouse_up`'s config overrides.

                      - `defer_loading: optional boolean or null`

                        Defer loading for this member. Must resolve to the same value on every enabled member of the toolset.

                      - `enabled: optional boolean or null`

                        Whether this member is offered to the model. Default is per member, per the toolset's documentation. A member whose enabled resolves false is withheld from the served schema.

                    - `middle_click: optional BetaComputerMiddleClickConfig or null`

                      `middle_click`'s config overrides.

                      - `defer_loading: optional boolean or null`

                        Defer loading for this member. Must resolve to the same value on every enabled member of the toolset.

                      - `enabled: optional boolean or null`

                        Whether this member is offered to the model. Default is per member, per the toolset's documentation. A member whose enabled resolves false is withheld from the served schema.

                    - `mouse_move: optional BetaComputerMouseMoveConfig or null`

                      `mouse_move`'s config overrides.

                      - `defer_loading: optional boolean or null`

                        Defer loading for this member. Must resolve to the same value on every enabled member of the toolset.

                      - `enabled: optional boolean or null`

                        Whether this member is offered to the model. Default is per member, per the toolset's documentation. A member whose enabled resolves false is withheld from the served schema.

                    - `right_click: optional BetaComputerRightClickConfig or null`

                      `right_click`'s config overrides.

                      - `defer_loading: optional boolean or null`

                        Defer loading for this member. Must resolve to the same value on every enabled member of the toolset.

                      - `enabled: optional boolean or null`

                        Whether this member is offered to the model. Default is per member, per the toolset's documentation. A member whose enabled resolves false is withheld from the served schema.

                    - `screenshot: optional BetaComputerScreenshotConfig or null`

                      `screenshot`'s config overrides.

                      - `defer_loading: optional boolean or null`

                        Defer loading for this member. Must resolve to the same value on every enabled member of the toolset.

                      - `enabled: optional boolean or null`

                        Whether this member is offered to the model. Default is per member, per the toolset's documentation. A member whose enabled resolves false is withheld from the served schema.

                    - `scroll: optional BetaComputerScrollConfig or null`

                      `scroll`'s config overrides.

                      - `defer_loading: optional boolean or null`

                        Defer loading for this member. Must resolve to the same value on every enabled member of the toolset.

                      - `enabled: optional boolean or null`

                        Whether this member is offered to the model. Default is per member, per the toolset's documentation. A member whose enabled resolves false is withheld from the served schema.

                    - `triple_click: optional BetaComputerTripleClickConfig or null`

                      `triple_click`'s config overrides.

                      - `defer_loading: optional boolean or null`

                        Defer loading for this member. Must resolve to the same value on every enabled member of the toolset.

                      - `enabled: optional boolean or null`

                        Whether this member is offered to the model. Default is per member, per the toolset's documentation. A member whose enabled resolves false is withheld from the served schema.

                    - `wait: optional BetaComputerWaitConfig or null`

                      `wait`'s config overrides.

                      - `defer_loading: optional boolean or null`

                        Defer loading for this member. Must resolve to the same value on every enabled member of the toolset.

                      - `enabled: optional boolean or null`

                        Whether this member is offered to the model. Default is per member, per the toolset's documentation. A member whose enabled resolves false is withheld from the served schema.

                    - `zoom: optional BetaComputerZoomConfig or null`

                      `zoom`'s config overrides.

                      - `defer_loading: optional boolean or null`

                        Defer loading for this member. Must resolve to the same value on every enabled member of the toolset.

                      - `enabled: optional boolean or null`

                        Whether this member is offered to the model. Default is per member, per the toolset's documentation. A member whose enabled resolves false is withheld from the served schema.

                - `BetaToolTextEditor20250124 object`

                  - `type: "text_editor_20250124"`

                  - `name: "str_replace_editor"`

                    Name of the tool.

                    This is how the tool will be called by the model and in `tool_use` blocks.

                  - `allowed_callers: optional array of "direct" or "code_execution_20250825" or "code_execution_20260120" or "code_execution_20260521"`

                    - `"direct"`

                    - `"code_execution_20250825"`

                    - `"code_execution_20260120"`

                    - `"code_execution_20260521"`

                  - `cache_control: optional BetaCacheControlEphemeral or null`

                    Create a cache control breakpoint at this content block.

                  - `defer_loading: optional boolean`

                    If true, tool will not be included in initial system prompt. Only loaded when returned via tool_reference from tool search.

                  - `input_examples: optional array of map[unknown]`

                  - `strict: optional boolean`

                    When true, guarantees schema validation on tool names and inputs

                - `BetaToolTextEditor20250429 object`

                  - `type: "text_editor_20250429"`

                  - `name: "str_replace_based_edit_tool"`

                    Name of the tool.

                    This is how the tool will be called by the model and in `tool_use` blocks.

                  - `allowed_callers: optional array of "direct" or "code_execution_20250825" or "code_execution_20260120" or "code_execution_20260521"`

                    - `"direct"`

                    - `"code_execution_20250825"`

                    - `"code_execution_20260120"`

                    - `"code_execution_20260521"`

                  - `cache_control: optional BetaCacheControlEphemeral or null`

                    Create a cache control breakpoint at this content block.

                  - `defer_loading: optional boolean`

                    If true, tool will not be included in initial system prompt. Only loaded when returned via tool_reference from tool search.

                  - `input_examples: optional array of map[unknown]`

                  - `strict: optional boolean`

                    When true, guarantees schema validation on tool names and inputs

                - `BetaToolTextEditor20250728 object`

                  - `type: "text_editor_20250728"`

                  - `name: "str_replace_based_edit_tool"`

                    Name of the tool.

                    This is how the tool will be called by the model and in `tool_use` blocks.

                  - `allowed_callers: optional array of "direct" or "code_execution_20250825" or "code_execution_20260120" or "code_execution_20260521"`

                    - `"direct"`

                    - `"code_execution_20250825"`

                    - `"code_execution_20260120"`

                    - `"code_execution_20260521"`

                  - `cache_control: optional BetaCacheControlEphemeral or null`

                    Create a cache control breakpoint at this content block.

                  - `defer_loading: optional boolean`

                    If true, tool will not be included in initial system prompt. Only loaded when returned via tool_reference from tool search.

                  - `input_examples: optional array of map[unknown]`

                  - `max_characters: optional number or null`

                    Maximum number of characters to display when viewing a file. If not specified, defaults to displaying the full file.

                    minimum: 1

                  - `strict: optional boolean`

                    When true, guarantees schema validation on tool names and inputs

                - `BetaWebSearchTool20250305 object`

                  - `type: "web_search_20250305"`

                  - `name: "web_search"`

                    Name of the tool.

                    This is how the tool will be called by the model and in `tool_use` blocks.

                  - `allowed_callers: optional array of "direct" or "code_execution_20250825" or "code_execution_20260120" or "code_execution_20260521"`

                    - `"direct"`

                    - `"code_execution_20250825"`

                    - `"code_execution_20260120"`

                    - `"code_execution_20260521"`

                  - `allowed_domains: optional array of string or null`

                    If provided, only these domains will be included in results. Cannot be used alongside `blocked_domains`.

                  - `blocked_domains: optional array of string or null`

                    If provided, these domains will never appear in results. Cannot be used alongside `allowed_domains`.

                  - `cache_control: optional BetaCacheControlEphemeral or null`

                    Create a cache control breakpoint at this content block.

                  - `defer_loading: optional boolean`

                    If true, tool will not be included in initial system prompt. Only loaded when returned via tool_reference from tool search.

                  - `max_uses: optional number or null`

                    Maximum number of times the tool can be used in the API request.

                    minimum: 1

                  - `strict: optional boolean`

                    When true, guarantees schema validation on tool names and inputs

                  - `user_location: optional BetaUserLocation or null`

                    Parameters for the user's location. Used to provide more relevant search results.

                    - `type: "approximate"`

                    - `city: optional string or null`

                      The city of the user.

                      minLength: 1, maxLength: 255

                    - `country: optional string or null`

                      The two letter [ISO country code](https://en.wikipedia.org/wiki/ISO_3166-1_alpha-2) of the user.

                      minLength: 2, maxLength: 2

                    - `region: optional string or null`

                      The region of the user.

                      minLength: 1, maxLength: 255

                    - `timezone: optional string or null`

                      The [IANA timezone](https://nodatime.org/TimeZones) of the user.

                      minLength: 1, maxLength: 255

                - `BetaWebFetchTool20250910 object`

                  - `type: "web_fetch_20250910"`

                  - `name: "web_fetch"`

                    Name of the tool.

                    This is how the tool will be called by the model and in `tool_use` blocks.

                  - `allowed_callers: optional array of "direct" or "code_execution_20250825" or "code_execution_20260120" or "code_execution_20260521"`

                    - `"direct"`

                    - `"code_execution_20250825"`

                    - `"code_execution_20260120"`

                    - `"code_execution_20260521"`

                  - `allowed_domains: optional array of string or null`

                    List of domains to allow fetching from

                  - `blocked_domains: optional array of string or null`

                    List of domains to block fetching from

                  - `cache_control: optional BetaCacheControlEphemeral or null`

                    Create a cache control breakpoint at this content block.

                  - `citations: optional BetaCitationsConfigParam or null`

                    Citations configuration for fetched documents. Citations are disabled by default.

                    - `enabled: optional boolean`

                  - `defer_loading: optional boolean`

                    If true, tool will not be included in initial system prompt. Only loaded when returned via tool_reference from tool search.

                  - `max_content_tokens: optional number or null`

                    Maximum number of tokens used by including web page text content in the context. The limit is approximate and does not apply to binary content such as PDFs.

                    minimum: 1

                  - `max_uses: optional number or null`

                    Maximum number of times the tool can be used in the API request.

                    minimum: 1

                  - `strict: optional boolean`

                    When true, guarantees schema validation on tool names and inputs

                  - `url_sources: optional BetaWebFetchURLSources or null`

                    Which sources contribute to the set of URLs the tool may fetch. Omitted means every source.

                    - `client_tool_results: optional BetaWebFetchURLSourceAll or BetaWebFetchURLSourceNone or BetaWebFetchURLSourceOnly or BetaWebFetchURLSourceExcept`

                      Which client tools' results contribute fetchable URLs: "all", "none", or an only or except list of client tool names from tools[].

                      - `BetaWebFetchURLSourceAll object`

                        The `url_sources` variant under which a source contributes in
                        full: every result of the tool filter's source, or all user input.

                        - `type: "all"`

                      - `BetaWebFetchURLSourceNone object`

                        The `url_sources` variant under which a source contributes nothing:
                        no result of the tool filter's source, or no user input.

                        - `type: "none"`

                      - `BetaWebFetchURLSourceOnly object`

                        The tool filter variant under which only the named tools' results
                        contribute.

                        - `type: "only"`

                        - `tools: array of BetaWebFetchURLSourceToolReference`

                          - `type: "tool_reference"`

                          - `name: string`

                      - `BetaWebFetchURLSourceExcept object`

                        The tool filter variant under which every result but the named
                        tools' contributes.

                        - `type: "except"`

                        - `tools: array of BetaWebFetchURLSourceToolReference`

                          - `type: "tool_reference"`

                          - `name: string`

                    - `server_tool_results: optional BetaWebFetchURLSourceAll or BetaWebFetchURLSourceNone or BetaWebFetchURLSourceOnly or BetaWebFetchURLSourceExcept`

                      Which server tools' results contribute fetchable URLs: "all", "none", or an only or except list of server tool names from tools[]; only web_search and web_fetch results ever contribute.

                      - `BetaWebFetchURLSourceAll object`

                        The `url_sources` variant under which a source contributes in
                        full: every result of the tool filter's source, or all user input.

                      - `BetaWebFetchURLSourceNone object`

                        The `url_sources` variant under which a source contributes nothing:
                        no result of the tool filter's source, or no user input.

                      - `BetaWebFetchURLSourceOnly object`

                        The tool filter variant under which only the named tools' results
                        contribute.

                      - `BetaWebFetchURLSourceExcept object`

                        The tool filter variant under which every result but the named
                        tools' contributes.

                    - `user_input: optional BetaWebFetchURLSourceAll or BetaWebFetchURLSourceNone`

                      Whether URLs in user messages are fetchable: "all" or "none".

                      - `BetaWebFetchURLSourceAll object`

                        The `url_sources` variant under which a source contributes in
                        full: every result of the tool filter's source, or all user input.

                      - `BetaWebFetchURLSourceNone object`

                        The `url_sources` variant under which a source contributes nothing:
                        no result of the tool filter's source, or no user input.

                - `BetaWebSearchTool20260209 object`

                  - `type: "web_search_20260209"`

                  - `name: "web_search"`

                    Name of the tool.

                    This is how the tool will be called by the model and in `tool_use` blocks.

                  - `allowed_callers: optional array of "direct" or "code_execution_20250825" or "code_execution_20260120" or "code_execution_20260521"`

                    - `"direct"`

                    - `"code_execution_20250825"`

                    - `"code_execution_20260120"`

                    - `"code_execution_20260521"`

                  - `allowed_domains: optional array of string or null`

                    If provided, only these domains will be included in results. Cannot be used alongside `blocked_domains`.

                  - `blocked_domains: optional array of string or null`

                    If provided, these domains will never appear in results. Cannot be used alongside `allowed_domains`.

                  - `cache_control: optional BetaCacheControlEphemeral or null`

                    Create a cache control breakpoint at this content block.

                  - `defer_loading: optional boolean`

                    If true, tool will not be included in initial system prompt. Only loaded when returned via tool_reference from tool search.

                  - `max_uses: optional number or null`

                    Maximum number of times the tool can be used in the API request.

                    minimum: 1

                  - `strict: optional boolean`

                    When true, guarantees schema validation on tool names and inputs

                  - `user_location: optional BetaUserLocation or null`

                    Parameters for the user's location. Used to provide more relevant search results.

                - `BetaWebFetchTool20260209 object`

                  - `type: "web_fetch_20260209"`

                  - `name: "web_fetch"`

                    Name of the tool.

                    This is how the tool will be called by the model and in `tool_use` blocks.

                  - `allowed_callers: optional array of "direct" or "code_execution_20250825" or "code_execution_20260120" or "code_execution_20260521"`

                    - `"direct"`

                    - `"code_execution_20250825"`

                    - `"code_execution_20260120"`

                    - `"code_execution_20260521"`

                  - `allowed_domains: optional array of string or null`

                    List of domains to allow fetching from

                  - `blocked_domains: optional array of string or null`

                    List of domains to block fetching from

                  - `cache_control: optional BetaCacheControlEphemeral or null`

                    Create a cache control breakpoint at this content block.

                  - `citations: optional BetaCitationsConfigParam or null`

                    Citations configuration for fetched documents. Citations are disabled by default.

                  - `defer_loading: optional boolean`

                    If true, tool will not be included in initial system prompt. Only loaded when returned via tool_reference from tool search.

                  - `max_content_tokens: optional number or null`

                    Maximum number of tokens used by including web page text content in the context. The limit is approximate and does not apply to binary content such as PDFs.

                    minimum: 1

                  - `max_uses: optional number or null`

                    Maximum number of times the tool can be used in the API request.

                    minimum: 1

                  - `strict: optional boolean`

                    When true, guarantees schema validation on tool names and inputs

                  - `url_sources: optional BetaWebFetchURLSources or null`

                    Which sources contribute to the set of URLs the tool may fetch. Omitted means every source.

                - `BetaWebFetchTool20260309 object`

                  Web fetch tool with use_cache parameter for bypassing cached content.

                  - `type: "web_fetch_20260309"`

                  - `name: "web_fetch"`

                    Name of the tool.

                    This is how the tool will be called by the model and in `tool_use` blocks.

                  - `allowed_callers: optional array of "direct" or "code_execution_20250825" or "code_execution_20260120" or "code_execution_20260521"`

                    - `"direct"`

                    - `"code_execution_20250825"`

                    - `"code_execution_20260120"`

                    - `"code_execution_20260521"`

                  - `allowed_domains: optional array of string or null`

                    List of domains to allow fetching from

                  - `blocked_domains: optional array of string or null`

                    List of domains to block fetching from

                  - `cache_control: optional BetaCacheControlEphemeral or null`

                    Create a cache control breakpoint at this content block.

                  - `citations: optional BetaCitationsConfigParam or null`

                    Citations configuration for fetched documents. Citations are disabled by default.

                  - `defer_loading: optional boolean`

                    If true, tool will not be included in initial system prompt. Only loaded when returned via tool_reference from tool search.

                  - `max_content_tokens: optional number or null`

                    Maximum number of tokens used by including web page text content in the context. The limit is approximate and does not apply to binary content such as PDFs.

                    minimum: 1

                  - `max_uses: optional number or null`

                    Maximum number of times the tool can be used in the API request.

                    minimum: 1

                  - `strict: optional boolean`

                    When true, guarantees schema validation on tool names and inputs

                  - `url_sources: optional BetaWebFetchURLSources or null`

                    Which sources contribute to the set of URLs the tool may fetch. Omitted means every source.

                  - `use_cache: optional boolean`

                    Whether to use cached content. Set to false to bypass the cache and fetch fresh content. Only set to false when the user explicitly requests fresh content or when fetching rapidly-changing sources.

                - `BetaWebSearchTool20260318 object`

                  - `type: "web_search_20260318"`

                  - `name: "web_search"`

                    Name of the tool.

                    This is how the tool will be called by the model and in `tool_use` blocks.

                  - `allowed_callers: optional array of "direct" or "code_execution_20250825" or "code_execution_20260120" or "code_execution_20260521"`

                    - `"direct"`

                    - `"code_execution_20250825"`

                    - `"code_execution_20260120"`

                    - `"code_execution_20260521"`

                  - `allowed_domains: optional array of string or null`

                    If provided, only these domains will be included in results. Cannot be used alongside `blocked_domains`.

                  - `blocked_domains: optional array of string or null`

                    If provided, these domains will never appear in results. Cannot be used alongside `allowed_domains`.

                  - `cache_control: optional BetaCacheControlEphemeral or null`

                    Create a cache control breakpoint at this content block.

                  - `defer_loading: optional boolean`

                    If true, tool will not be included in initial system prompt. Only loaded when returned via tool_reference from tool search.

                  - `max_uses: optional number or null`

                    Maximum number of times the tool can be used in the API request.

                    minimum: 1

                  - `response_inclusion: optional "full" or "excluded"`

                    How this tool's result blocks appear in the API response when the result was consumed by a completed code_execution call in the same turn. 'full' returns the complete content (default). 'excluded' drops the nested server_tool_use and result block pair entirely. Results from direct calls, or from code_execution calls that paused before completing, are always returned in full so they can be sent back on the next turn.

                    - `"full"`

                    - `"excluded"`

                  - `strict: optional boolean`

                    When true, guarantees schema validation on tool names and inputs

                  - `user_location: optional BetaUserLocation or null`

                    Parameters for the user's location. Used to provide more relevant search results.

                - `BetaWebFetchTool20260318 object`

                  - `type: "web_fetch_20260318"`

                  - `name: "web_fetch"`

                    Name of the tool.

                    This is how the tool will be called by the model and in `tool_use` blocks.

                  - `allowed_callers: optional array of "direct" or "code_execution_20250825" or "code_execution_20260120" or "code_execution_20260521"`

                    - `"direct"`

                    - `"code_execution_20250825"`

                    - `"code_execution_20260120"`

                    - `"code_execution_20260521"`

                  - `allowed_domains: optional array of string or null`

                    List of domains to allow fetching from

                  - `blocked_domains: optional array of string or null`

                    List of domains to block fetching from

                  - `cache_control: optional BetaCacheControlEphemeral or null`

                    Create a cache control breakpoint at this content block.

                  - `citations: optional BetaCitationsConfigParam or null`

                    Citations configuration for fetched documents. Citations are disabled by default.

                  - `defer_loading: optional boolean`

                    If true, tool will not be included in initial system prompt. Only loaded when returned via tool_reference from tool search.

                  - `max_content_tokens: optional number or null`

                    Maximum number of tokens used by including web page text content in the context. The limit is approximate and does not apply to binary content such as PDFs.

                    minimum: 1

                  - `max_uses: optional number or null`

                    Maximum number of times the tool can be used in the API request.

                    minimum: 1

                  - `response_inclusion: optional "full" or "excluded"`

                    How this tool's result blocks appear in the API response when the result was consumed by a completed code_execution call in the same turn. 'full' returns the complete content (default). 'excluded' drops the nested server_tool_use and result block pair entirely. Results from direct calls, or from code_execution calls that paused before completing, are always returned in full so they can be sent back on the next turn.

                    - `"full"`

                    - `"excluded"`

                  - `strict: optional boolean`

                    When true, guarantees schema validation on tool names and inputs

                  - `url_sources: optional BetaWebFetchURLSources or null`

                    Which sources contribute to the set of URLs the tool may fetch. Omitted means every source.

                  - `use_cache: optional boolean`

                    Whether to use cached content. Set to false to bypass the cache and fetch fresh content. Only set to false when the user explicitly requests fresh content or when fetching rapidly-changing sources.

                - `BetaAdvisorTool20260301 object`

                  - `type: "advisor_20260301"`

                  - `model: Model`

                    The model that will complete your prompt.

                    See [models](https://docs.anthropic.com/en/docs/models-overview) for additional details and options.

                    - `"claude-opus-5-6"`

                      Powerful intelligence for coding, knowledge work, and long-running agents

                    - `"claude-sonnet-5-6"`

                      Efficient model for coding and agents

                    - `"claude-fable-5-2"`

                      Built for the most ambitious work in coding, enterprise workflows, and the sciences

                    - `"claude-mythos-5-2"`

                      Built for the most demanding cybersecurity and life sciences research, available through verification programs

                    - `"claude-haiku-5-5"`

                      Fastest model for high-volume, real-time tasks

                    - `"claude-sonnet-5-5"`

                      Efficient model for coding and agents

                    - `"claude-fable-5-1"`

                      Frontier intelligence for ambitious tasks across coding, scientific discovery, and enterprise workflows

                    - `"claude-opus-5-5"`

                      Powerful intelligence for coding, knowledge work, and long-running agents

                    - `"claude-mythos-5-1"`

                      Our most capable model for cybersecurity and biology research, available through trusted access programs

                    - `"claude-sonnet-5"`

                      Efficient model for coding and agents

                    - `"claude-fable-5"`

                      Next generation of intelligence for the hardest knowledge work and coding problems

                    - `"claude-mythos-5"`

                      Most capable model for cybersecurity and biology research

                    - `"claude-opus-5"`

                      Powerful intelligence for long-running agents and coding

                    - `"claude-opus-4-8"`

                      Powerful intelligence for long-running agents and coding

                    - `"claude-opus-4-7"`

                      Powerful intelligence for long-running agents and coding

                    - `"claude-opus-4-6"`

                      Powerful intelligence for long-running agents and coding

                    - `"claude-sonnet-4-6"`

                      Best combination of speed and intelligence

                    - `"claude-haiku-4-5"`

                    - `"claude-haiku-4-5-20251001"`

                    - `"claude-opus-4-5"`

                      **Deprecated**: Will reach end-of-life on January 22, 2027. Please migrate to claude-opus-5-5. Visit https://docs.anthropic.com/en/docs/resources/model-deprecations for more information.

                      Powerful intelligence for long-running agents and coding

                    - `"claude-opus-4-5-20251101"`

                      **Deprecated**: Will reach end-of-life on January 22, 2027. Please migrate to claude-opus-5-5. Visit https://docs.anthropic.com/en/docs/resources/model-deprecations for more information.

                      Powerful intelligence for long-running agents and coding

                    - `string`

                  - `name: "advisor"`

                    Name of the tool.

                    This is how the tool will be called by the model and in `tool_use` blocks.

                  - `allowed_callers: optional array of "direct" or "code_execution_20250825" or "code_execution_20260120" or "code_execution_20260521"`

                    - `"direct"`

                    - `"code_execution_20250825"`

                    - `"code_execution_20260120"`

                    - `"code_execution_20260521"`

                  - `cache_control: optional BetaCacheControlEphemeral or null`

                    Create a cache control breakpoint at this content block.

                  - `caching: optional BetaCacheControlEphemeral or null`

                    Caching for the advisor's own prompt. When set, each advisor call writes a cache entry at the given TTL so subsequent calls in the same conversation read the stable prefix. When omitted, the advisor prompt is not cached.

                  - `defer_loading: optional boolean`

                    If true, tool will not be included in initial system prompt. Only loaded when returned via tool_reference from tool search.

                  - `max_tokens: optional number or null`

                    Bounds the advisor's total output (thinking + text) per call. When the advisor hits this cap, the returned advisor_result or advisor_redacted_result block carries stop_reason='max_tokens', and a truncation note is appended to the advice text the worker model sees (inside the encrypted blob in redacted mode). When set, the API also passes the advisor its remaining-token budget, so the advisor shapes its output toward the cap. When omitted, the advisor model's default output cap applies and the API doesn't pass a budget.

                    minimum: 1024

                  - `max_uses: optional number or null`

                    Maximum number of times the tool can be used in the API request.

                    minimum: 1

                  - `strict: optional boolean`

                    When true, guarantees schema validation on tool names and inputs

                - `BetaToolSearchToolBM25_20251119 object`

                  - `type: "tool_search_tool_bm25_20251119" or "tool_search_tool_bm25"`

                    - `"tool_search_tool_bm25_20251119"`

                    - `"tool_search_tool_bm25"`

                  - `name: "tool_search_tool_bm25"`

                    Name of the tool.

                    This is how the tool will be called by the model and in `tool_use` blocks.

                  - `allowed_callers: optional array of "direct" or "code_execution_20250825" or "code_execution_20260120" or "code_execution_20260521"`

                    - `"direct"`

                    - `"code_execution_20250825"`

                    - `"code_execution_20260120"`

                    - `"code_execution_20260521"`

                  - `cache_control: optional BetaCacheControlEphemeral or null`

                    Create a cache control breakpoint at this content block.

                  - `defer_loading: optional boolean`

                    If true, tool will not be included in initial system prompt. Only loaded when returned via tool_reference from tool search.

                  - `strict: optional boolean`

                    When true, guarantees schema validation on tool names and inputs

                - `BetaToolSearchToolRegex20251119 object`

                  - `type: "tool_search_tool_regex_20251119" or "tool_search_tool_regex"`

                    - `"tool_search_tool_regex_20251119"`

                    - `"tool_search_tool_regex"`

                  - `name: "tool_search_tool_regex"`

                    Name of the tool.

                    This is how the tool will be called by the model and in `tool_use` blocks.

                  - `allowed_callers: optional array of "direct" or "code_execution_20250825" or "code_execution_20260120" or "code_execution_20260521"`

                    - `"direct"`

                    - `"code_execution_20250825"`

                    - `"code_execution_20260120"`

                    - `"code_execution_20260521"`

                  - `cache_control: optional BetaCacheControlEphemeral or null`

                    Create a cache control breakpoint at this content block.

                  - `defer_loading: optional boolean`

                    If true, tool will not be included in initial system prompt. Only loaded when returned via tool_reference from tool search.

                  - `strict: optional boolean`

                    When true, guarantees schema validation on tool names and inputs

                - `BetaMCPToolset object`

                  Configuration for a group of tools from an MCP server.

                  Allows configuring enabled status and defer_loading for all tools
                  from an MCP server, with optional per-tool overrides.

                  - `type: "mcp_toolset"`

                  - `mcp_server_name: string`

                    Name of the MCP server to configure tools for

                    minLength: 1, maxLength: 255

                  - `cache_control: optional BetaCacheControlEphemeral or null`

                    Create a cache control breakpoint at this content block.

                  - `configs: optional map[BetaMCPToolConfig] or null`

                    Configuration overrides for specific tools, keyed by tool name

                    - `defer_loading: optional boolean`

                    - `enabled: optional boolean`

                  - `default_config: optional BetaMCPToolDefaultConfig`

                    Default configuration applied to all tools from this server

                    - `defer_loading: optional boolean`

                    - `enabled: optional boolean`

                  - `tools: optional array of BetaMCPToolParam or null`

                    The server's tool listing, pinned: when present, the server is not asked for its tools before sampling and exactly these entries, with `default_config` and `configs` applied, are the toolset's tools. Copy it from the `mcp_tool_listing` block of an earlier response.

                    - `input_schema: map[unknown]`

                      The tool's input schema as the MCP server lists it, verbatim.

                    - `name: string`

                      The tool's name as the MCP server lists it (not prefixed with the server name).

                      minLength: 1

                    - `description: optional string or null`

                      The tool's description as the MCP server lists it.

                - `BetaWaitTool20261101 object`

                  The tool that the model calls when it has nothing to do until a running
                  tool call has a result.

                  Declare it from the first request of a conversation, so that `tools` does not
                  change midway. A request must declare it once `messages` holds a `tool_result`
                  whose `status` is `running`, or a later result for the same call.

                  The API does not wait. After a `wait` call, send your next request when a
                  result is ready, or when any `timeout_seconds` in the `wait` call's input or
                  your `max_wait_seconds` has passed. In that request, answer the `wait` call
                  with a `tool_result` of its own, and send each ready result as a `tool_result`
                  with the `tool_use_id` of the call that it belongs to.

                  - `type: "wait_20261101"`

                  - `name: "wait"`

                    Name of the tool.

                    This is how the tool will be called by the model and in `tool_use` blocks.

                  - `cache_control: optional BetaCacheControlEphemeral or null`

                    Create a cache control breakpoint at this content block.

                  - `max_wait_seconds: optional number`

                    The longest that one wait may last, in seconds. The model is told this limit. The API does not enforce it, so your code must end the wait.

                    minimum: 1, maximum: 86400

        - `BetaResponseToolRemovalBlock object`

          An entry of a `compaction` block's `tool_changes`: a tool of the
          request's `tools` (or an MCP tool or toolset) that the compacted range
          withdrew. Send it back unchanged.

          - `type: "tool_removal"`

            default: tool_removal

          - `tool: BetaResponseToolChangeToolReference or BetaResponseToolChangeMCPToolReference or BetaResponseToolChangeMCPToolsetReference`

            A reference to the withdrawn `tools` entry, MCP tool or MCP toolset.

            - `BetaResponseToolChangeToolReference object`

              Reference to a single tool, by the name the model uses to call it, as
              a `compaction` block's `tool_changes` entry reports it: a tool
              declared in `tools` or defined by an earlier `tool_addition` block.
              Send it back unchanged with the block.

            - `BetaResponseToolChangeMCPToolReference object`

              Reference to a single MCP tool, by its server and its name on that
              server, as a `compaction` block's `tool_changes` entry reports it.
              Send it back unchanged with the block.

            - `BetaResponseToolChangeMCPToolsetReference object`

              Reference to every tool in the named MCP server's toolset, as a
              `compaction` block's `tool_changes` entry reports it. Send it back
              unchanged with the block.

    - `BetaFallbackBlock object`

      Marks the point in `content` where one model's output gives way to the next.

      One block appears per hop where a preceding model actually ran this turn and
      declined. A turn where no preceding model ran and declined has no such
      boundary and carries no block — the signal for whether a fallback model
      served the response is the presence of a `fallback_message` entry in
      `usage.iterations`, not this block.

      The block is treated like a server-tool content block for streaming: it
      arrives via the standard `content_block_start` / `content_block_stop`
      pair and carries no deltas.

      - `type: "fallback"`

        default: fallback

      - `from: BetaFallbackInfo`

        The model whose output ends at this point — the model that declined at this hop. When the declining hop is the requested model, its `model` echoes the top-level `model` string the caller sent (alias or canonical); when the declining hop is a fallback model, its `model` is that model's canonical id.

        - `model: Model`

          The model that will complete your prompt.

          See [models](https://docs.anthropic.com/en/docs/models-overview) for additional details and options.

      - `to: BetaFallbackInfo`

        The fallback model producing the content that follows this block. Its `model` is always the canonical id.

      - `trigger: BetaFallbackRefusalTrigger`

        What caused the `from` model to hand over at this hop.

        - `type: "refusal"`

          default: refusal

        - `category: "cyber" or "bio" or "frontier_llm" or 3 more or null`

          The policy category that triggered the `from` model's refusal at this hop. `null` when the refusal doesn't map to a named category. Same vocabulary as `stop_details.category`.

          - `"cyber"`

            The request could enable cyber harm, such as malware or exploit development. Benign cybersecurity work can also trigger this category.

          - `"bio"`

            The request could enable biological harm, such as dangerous lab methods. Beneficial life sciences work can also trigger this category.

          - `"frontier_llm"`

            The request may involve work that could speed up frontier AI development. Adjacent AI research work can also trigger this category.

          - `"reasoning_extraction"`

            The request asks the model to reproduce its internal reasoning in the response text. To get reasoning in a structured form instead, use [adaptive thinking](https://platform.claude.com/docs/en/build-with-claude/adaptive-thinking?sdk=http).

          - `"general_harms"`

            The request could be related to an area that was determined as harmful. Benign work might sometimes trigger this category.

          - `"cryptanalysis"`

            The request could help with research aimed at breaking widely used cryptography deployed in real-world systems, including legacy or deprecated schemes, or at solving the math problems that this cryptography relies on. Benign math and cybersecurity work can also trigger this category.

    - `BetaMCPToolListingBlock object`

      The tool listing the server fetched from an MCP server while producing
      this response. Send the assistant message back unchanged, this block
      included, so later requests use this listing instead of asking the MCP
      server again.

      - `type: "mcp_tool_listing"`

        default: mcp_tool_listing

      - `mcp_server_name: string`

      - `tools: array of BetaMCPTool`

        - `input_schema: map[unknown]`

        - `name: string`

        - `description: optional string`

  - `index: number`

### Beta Raw Content Block Stop Event

- `BetaRawContentBlockStopEvent object`

  - `type: "content_block_stop"`

    default: content_block_stop

  - `index: number`

  - `incomplete: optional boolean`

    `true` when the block is left out of `content`, because the response stopped or a fallback model took over before the block was complete. A `fallback` block that follows has the same `index`. Do not run an incomplete `tool_use` block, or parse the input of an incomplete `tool_use`, `server_tool_use` or `mcp_tool_use` block. `false` when the block is in `content`.

### Beta Raw Message Delta Event

- `BetaRawMessageDeltaEvent object`

  - `type: "message_delta"`

    default: message_delta

  - `context_management: BetaContextManagementResponse or null`

    Information about context management strategies applied during the request

    - `applied_edits: array of BetaClearToolUses20250919EditResponse or BetaClearThinking20251015EditResponse`

      List of context management edits that were applied.

      - `BetaClearToolUses20250919EditResponse object`

        - `type: "clear_tool_uses_20250919"`

          The type of context management edit applied.

          default: clear_tool_uses_20250919

        - `cleared_input_tokens: number`

          Number of input tokens cleared by this edit.

          minimum: 0

        - `cleared_tool_uses: number`

          Number of tool uses that were cleared.

          minimum: 0

      - `BetaClearThinking20251015EditResponse object`

        - `type: "clear_thinking_20251015"`

          The type of context management edit applied.

          default: clear_thinking_20251015

        - `cleared_input_tokens: number`

          Number of input tokens cleared by this edit.

          minimum: 0

        - `cleared_thinking_turns: number`

          Number of thinking turns that were cleared.

          minimum: 0

  - `delta: object`

    - `container: BetaContainer or null`

      Information about the container used in this request.

      This will be non-null if a container tool (e.g. code execution) was used.

      - `id: string`

        Identifier for the container used in this request

      - `expires_at: string`

        The time at which the container will expire.

        format: date-time

      - `skills: array of BetaContainerSkill or null`

        Skills loaded in the container

        - `type: "anthropic" or "custom"`

          Type of skill - either 'anthropic' (built-in) or 'custom' (user-defined)

          - `"anthropic"`

          - `"custom"`

        - `skill_id: string`

          Skill ID

          minLength: 1, maxLength: 64

        - `version: string`

          The resolved version: a skill version ID for custom skills.

          minLength: 1, maxLength: 64

    - `stop_details: BetaStopDetails or null`

      Structured information about why model output stopped.

      This is `null` when the `stop_reason` has no additional detail to report.

      - `BetaRefusalStopDetails object`

        Structured information about a refusal.

        - `type: "refusal"`

          default: refusal

        - `category: "cyber" or "bio" or "frontier_llm" or 3 more or null`

          The policy category that triggered the refusal.

          `null` when the refusal doesn't map to a named category.

          - `"cyber"`

            The request could enable cyber harm, such as malware or exploit development. Benign cybersecurity work can also trigger this category.

          - `"bio"`

            The request could enable biological harm, such as dangerous lab methods. Beneficial life sciences work can also trigger this category.

          - `"frontier_llm"`

            The request may involve work that could speed up frontier AI development. Adjacent AI research work can also trigger this category.

          - `"reasoning_extraction"`

            The request asks the model to reproduce its internal reasoning in the response text. To get reasoning in a structured form instead, use [adaptive thinking](https://platform.claude.com/docs/en/build-with-claude/adaptive-thinking?sdk=http).

          - `"general_harms"`

            The request could be related to an area that was determined as harmful. Benign work might sometimes trigger this category.

          - `"cryptanalysis"`

            The request could help with research aimed at breaking widely used cryptography deployed in real-world systems, including legacy or deprecated schemes, or at solving the math problems that this cryptography relies on. Benign math and cybersecurity work can also trigger this category.

        - `explanation: string or null`

          Human-readable explanation of the refusal.

          This text is not guaranteed to be stable. `null` when no explanation is available for the category.

        - `fallback_credit_token: string or null`

          Opaque code that refunds the cache-miss cost when retrying this refused
          request on the fallback model. Pass it as `fallback_credit_token` on the
          retry request. Expires 5 minutes after the refusal.

          The retry is sent either with the same request body (`system`, `messages`,
          `tools`, and other render-shaping fields), or with the same body plus one
          appended `assistant` message whose content is the partial text (with any
          trailing whitespace stripped from the final text block) and paired
          server-tool blocks from this refusal — which also authorizes that
          appended turn as an assistant-prefill continuation on models that otherwise
          disallow prefill. A token minted mid-server-tool-loop whose partial content
          was continuable may only be redeemed the second way — if a same-body retry
          is rejected with a 400 saying the token must be redeemed by continuing the
          partial response, retry the second way instead. Either way: same workspace,
          same platform; a mismatch is a 400. Resending a token for an already-warm
          prefix is permitted but yields no additional credit.

          `null` when the refused model isn't eligible for a fallback credit.

        - `fallback_has_prefill_claim: boolean or null`

          Whether the accompanying `fallback_credit_token` may be redeemed with the
          appended-assistant retry form. Only set when `fallback_credit_token` is
          present.

          `true`: retry by resending the same request body plus one appended
          `assistant` message whose content is this response's `content` with any
          trailing whitespace stripped from the final text block and unpaired
          `tool_use` blocks omitted (the same appended-turn shape described on
          `fallback_credit_token`), with the token attached. `false`: retry by
          resending the original request body unchanged, with the token attached —
          the appended-assistant form is not available for this refusal (no
          continuable partial content, or the request uses `output_format` or a
          `tool_choice` that forces tool use). One exception: when the request used
          `output_format` or a forced `tool_choice` and the refusal arrived after
          server tools (including MCP connector tools) had already executed, the
          token may not be redeemable by either retry form; if the exact-body retry
          is then rejected with a 400 saying the token must be redeemed by
          continuing the partial response, discard the token and retry without it.

          Advisory: if an appended-assistant retry is rejected with a 400 despite
          `true`, fall back to resending the original request body with the token.

        - `recommended_model: string or null`

          The server's suggested retry target for this refusal. Populated when a fallback attempt could not be made (the fallback model's rate limit was exhausted, or it was overloaded); names the fallback model the caller can retry directly. Null otherwise.

        - `resumption: BetaRefusalStopDetailsResumption or null`

          Whether another model can take over the turn with a token. `null` when the request does not enable `resumption`. When it is set, `fallback_credit_token` and `fallback_has_prefill_claim` are `null`.

          - `BetaResumptionAvailableOnOtherModel object`

            This refusal has a token for another model.

            - `type: "available_on_other_model"`

              default: available_on_other_model

            - `token: string`

              Opaque token that lets another model take over the turn. Send the request again with `model` set to a permitted fallback target of the model that refused, without `fallbacks`, and with `resumption` set to `{"type": "enabled", "token": "..."}`, using this value as the token. To continue the turn, end `messages` in all of the complete blocks of the turn. To start again, send none of them. The token expires 5 minutes after the refusal.

          - `BetaResumptionUnavailable object`

            This stop has no token.

            - `type: "unavailable"`

              default: unavailable

      - `BetaPauseStopDetails object`

        The server paused the turn. The caller continues it by sending the request again with the response's content at the end of `messages` in an `assistant` message. That request also sends the token, or disables `resumption`.

        - `type: "pause_turn"`

          default: pause_turn

        - `resumption: BetaStopDetailsResumption`

          Whether this stop has a token.

          - `BetaResumptionAvailable object`

            This stop has a token.

            - `type: "available"`

              default: available

            - `token: string`

              Opaque token that continues the turn. Send the request again with the response's content at the end of `messages` in an `assistant` message, and `resumption` set to `{"type": "enabled", "token": "..."}`, using this value as the token.

              Store the token and send it back unchanged, within 24 hours. It can be far larger than the rest of the response, and its size and encoding can change.

          - `BetaResumptionUnavailable object`

            This stop has no token.

      - `BetaMaxTokensStopDetails object`

        The response reached `max_tokens`.

        - `type: "max_tokens"`

          default: max_tokens

        - `resumption: BetaStopDetailsResumption`

          Whether this stop has a token.

      - `BetaServerTimeoutStopDetails object`

        The response reached the server timeout.

        - `type: "server_timeout"`

          default: server_timeout

        - `resumption: BetaStopDetailsResumption`

          Whether this stop has a token.

      - `BetaEndTurnStopDetails object`

        The model reached a natural stopping point.

        - `type: "end_turn"`

          default: end_turn

      - `BetaToolUseStopDetails object`

        The model called one or more tools.

        - `type: "tool_use"`

          default: tool_use

      - `BetaStopSequenceStopDetails object`

        The model wrote a stop sequence.

        - `type: "stop_sequence"`

          default: stop_sequence

      - `BetaCompactionStopDetails object`

        The server compacted the conversation.

        - `type: "compaction"`

          default: compaction

      - `BetaModelContextWindowExceededStopDetails object`

        The turn filled the model's context window.

        - `type: "model_context_window_exceeded"`

          default: model_context_window_exceeded

      - `BetaSchemaEnforcementFailedStopDetails object`

        The model's output didn't match your schema.

        - `type: "schema_enforcement_failed"`

          default: schema_enforcement_failed

    - `stop_reason: BetaStopReason or null`

      - `"end_turn"`

      - `"max_tokens"`

      - `"stop_sequence"`

      - `"tool_use"`

      - `"pause_turn"`

      - `"server_timeout"`

      - `"compaction"`

      - `"refusal"`

      - `"model_context_window_exceeded"`

      - `"schema_enforcement_failed"`

    - `stop_sequence: string or null`

  - `usage: BetaMessageDeltaUsage`

    Billing and rate-limit usage.

    Anthropic's API bills and rate-limits by token counts, as tokens represent the underlying cost to our systems.

    Under the hood, the API transforms requests into a format suitable for the model. The model's output then goes through a parsing stage before becoming an API response. As a result, the token counts in `usage` will not match one-to-one with the exact visible content of an API request or response.

    For example, `output_tokens` will be non-zero, even for an empty string response from Claude.

    Total input tokens in a request is the summation of `input_tokens`, `cache_creation_input_tokens`, and `cache_read_input_tokens`.

    - `cache_creation_input_tokens: number or null`

      The cumulative number of input tokens used to create the cache entry.

      minimum: 0

    - `cache_read_input_tokens: number or null`

      The cumulative number of input tokens read from the cache.

      minimum: 0

    - `fallback_credit: BetaFallbackCreditUsage or null`

      Outcome of the `fallback_credit_token` presented on this request.

      Present on every response to a non-batch request that carried a
      `fallback_credit_token`, in either redemption mode; absent otherwise (batch
      items accept and ignore the token and carry no outcome object).

      - `status: BetaFallbackCreditRedeemed or BetaFallbackCreditNotApplied`

        Whether the fallback-credit reprice was applied to this response's billing.

        A union discriminated on `type`. `redeemed`: the retry is billed as if
        the conversation had been on the retry model all along — including when the
        resulting shift is zero because there was nothing to move. `not_applied`:
        no reprice was applied; the arm's `reason` says why.

        - `BetaFallbackCreditRedeemed object`

          The reprice was applied: the retry is billed as if the conversation
          had been on the retry model all along.

          - `type: "redeemed"`

            default: redeemed

        - `BetaFallbackCreditNotApplied object`

          No reprice was applied; `reason` says why.

          - `type: "not_applied"`

            default: not_applied

          - `reason: "body_mismatch" or "continuation_excluded" or "continuation_only" or 9 more`

            Why the reprice was not applied.

            A closed enum; additions to the redemption-check vocabulary arrive as
            deliberate schema updates.

            - `"body_mismatch"`

            - `"continuation_excluded"`

            - `"continuation_only"`

            - `"expired"`

            - `"invalid_target_model"`

            - `"not_enabled"`

            - `"reprice_unavailable"`

            - `"temporarily_unavailable"`

            - `"variant_fields_present"`

            - `"wrong_organization"`

            - `"wrong_platform"`

            - `"wrong_workspace"`

          - `remove_to_redeem: optional array of string or null`

            Request fields to remove before retrying, so the retry can redeem this
            token.

            Present exactly when `reason` is `variant_fields_present` — never null,
            never an empty array; absent otherwise. Fields are named only from your own request, and only after
            the sealed variant hash matched. A served best-effort retry has already
            been billed at normal price; nothing redeems retroactively, but a corrected
            re-send inside the token's five-minute window can still redeem.

    - `input_tokens: number or null`

      The cumulative number of input tokens which were used.

      minimum: 0

    - `iterations: BetaIterationsUsage or null`

      Per-iteration token usage breakdown.

      Each entry represents one sampling iteration, with its own input/output token counts and cache statistics, discriminated by `type`. For `message` entries (model sampling iterations, such as the turns of a server-side tool use loop), this allows you to:

      - Calculate the context window size from the last `message` entry
      - Understand token accumulation across server-side tool use loops

      A `compaction` entry reports the token usage of the compaction operation itself — the server-side request that summarizes the context being closed — NOT the size of the context that was compacted away, and its token counts can be much smaller than that closed context (for example, a compaction that closes a ~200k-token context can report only a few thousand tokens). Do not derive the context window size from a `compaction` entry, even when it is the last entry. A `compaction` entry's tokens are not included in the top-level `usage` fields. When an input-token trigger is in effect (the default — 150,000 tokens unless configured otherwise), each `compaction` entry closes a context that had reached at least that threshold, though the context can exceed it by the final iteration's output and tool results.

      - `BetaMessageIterationUsage object`

        Token usage for a sampling iteration.

        - `type: "message"`

          Usage for a sampling iteration

          default: message

        - `cache_creation: BetaCacheCreation or null`

          Breakdown of cached tokens by TTL

          - `ephemeral_1h_input_tokens: number`

            The number of input tokens used to create the 1 hour cache entry.

            default: 0, minimum: 0

          - `ephemeral_5m_input_tokens: number`

            The number of input tokens used to create the 5 minute cache entry.

            default: 0, minimum: 0

        - `cache_creation_input_tokens: number`

          The number of input tokens used to create the cache entry.

          default: 0, minimum: 0

        - `cache_read_input_tokens: number`

          The number of input tokens read from the cache.

          default: 0, minimum: 0

        - `input_tokens: number`

          The number of input tokens which were used.

          minimum: 0

        - `model: Model or null`

          The model that will complete your prompt.

          See [models](https://docs.anthropic.com/en/docs/models-overview) for additional details and options.

          - `"claude-opus-5-6"`

            Powerful intelligence for coding, knowledge work, and long-running agents

          - `"claude-sonnet-5-6"`

            Efficient model for coding and agents

          - `"claude-fable-5-2"`

            Built for the most ambitious work in coding, enterprise workflows, and the sciences

          - `"claude-mythos-5-2"`

            Built for the most demanding cybersecurity and life sciences research, available through verification programs

          - `"claude-haiku-5-5"`

            Fastest model for high-volume, real-time tasks

          - `"claude-sonnet-5-5"`

            Efficient model for coding and agents

          - `"claude-fable-5-1"`

            Frontier intelligence for ambitious tasks across coding, scientific discovery, and enterprise workflows

          - `"claude-opus-5-5"`

            Powerful intelligence for coding, knowledge work, and long-running agents

          - `"claude-mythos-5-1"`

            Our most capable model for cybersecurity and biology research, available through trusted access programs

          - `"claude-sonnet-5"`

            Efficient model for coding and agents

          - `"claude-fable-5"`

            Next generation of intelligence for the hardest knowledge work and coding problems

          - `"claude-mythos-5"`

            Most capable model for cybersecurity and biology research

          - `"claude-opus-5"`

            Powerful intelligence for long-running agents and coding

          - `"claude-opus-4-8"`

            Powerful intelligence for long-running agents and coding

          - `"claude-opus-4-7"`

            Powerful intelligence for long-running agents and coding

          - `"claude-opus-4-6"`

            Powerful intelligence for long-running agents and coding

          - `"claude-sonnet-4-6"`

            Best combination of speed and intelligence

          - `"claude-haiku-4-5"`

          - `"claude-haiku-4-5-20251001"`

          - `"claude-opus-4-5"`

            **Deprecated**: Will reach end-of-life on January 22, 2027. Please migrate to claude-opus-5-5. Visit https://docs.anthropic.com/en/docs/resources/model-deprecations for more information.

            Powerful intelligence for long-running agents and coding

          - `"claude-opus-4-5-20251101"`

            **Deprecated**: Will reach end-of-life on January 22, 2027. Please migrate to claude-opus-5-5. Visit https://docs.anthropic.com/en/docs/resources/model-deprecations for more information.

            Powerful intelligence for long-running agents and coding

          - `string`

        - `output_tokens: number`

          The number of output tokens which were used.

          minimum: 0

      - `BetaCompactionIterationUsage object`

        Token usage for a compaction iteration.

        - `type: "compaction"`

          Usage for a compaction iteration

          default: compaction

        - `cache_creation: BetaCacheCreation or null`

          Breakdown of cached tokens by TTL

        - `cache_creation_input_tokens: number`

          The number of input tokens used to create the cache entry.

          default: 0, minimum: 0

        - `cache_read_input_tokens: number`

          The number of input tokens read from the cache.

          default: 0, minimum: 0

        - `input_tokens: number`

          The number of input tokens which were used.

          minimum: 0

        - `output_tokens: number`

          The number of output tokens which were used.

          minimum: 0

      - `BetaAdvisorMessageIterationUsage object`

        Token usage for an advisor sub-inference iteration.

        - `type: "advisor_message"`

          Usage for an advisor sub-inference iteration

          default: advisor_message

        - `cache_creation: BetaCacheCreation or null`

          Breakdown of cached tokens by TTL

        - `cache_creation_input_tokens: number`

          The number of input tokens used to create the cache entry.

          default: 0, minimum: 0

        - `cache_read_input_tokens: number`

          The number of input tokens read from the cache.

          default: 0, minimum: 0

        - `input_tokens: number`

          The number of input tokens which were used.

          minimum: 0

        - `model: Model`

          The model that will complete your prompt.

          See [models](https://docs.anthropic.com/en/docs/models-overview) for additional details and options.

        - `output_tokens: number`

          The number of output tokens which were used.

          minimum: 0

      - `BetaFallbackMessageIterationUsage object`

        Token usage for the fallback-model attempt of a server-side fallback request.

        The terminal entry of a fallback-served turn: when a fallback hop's
        output is the returned message, the entry for the iteration that
        completed it carries this type in place of `message`. A declined hop
        and the serving hop's earlier tool-loop iterations produce `message`
        entries. Whether a fallback model served the response is signalled by
        the presence of this entry in `usage.iterations`.

        - `type: "fallback_message"`

          Usage for the fallback-model attempt that served the response

          default: fallback_message

        - `cache_creation: BetaCacheCreation or null`

          Breakdown of cached tokens by TTL

        - `cache_creation_input_tokens: number`

          The number of input tokens used to create the cache entry.

          default: 0, minimum: 0

        - `cache_read_input_tokens: number`

          The number of input tokens read from the cache.

          default: 0, minimum: 0

        - `input_tokens: number`

          The number of input tokens which were used.

          minimum: 0

        - `model: Model`

          The model that will complete your prompt.

          See [models](https://docs.anthropic.com/en/docs/models-overview) for additional details and options.

        - `output_tokens: number`

          The number of output tokens which were used.

          minimum: 0

    - `output_tokens: number`

      The cumulative number of output tokens which were used.

    - `output_tokens_details: BetaOutputTokensDetails or null`

      Breakdown of output tokens by category.

      `output_tokens` remains the inclusive, authoritative total used for billing.
      This object provides a read-only decomposition for observability — for example,
      how many of the billed output tokens were spent on internal reasoning that may
      have been summarized before being returned to you.

      - `thinking_tokens: number`

        Number of output tokens the model generated as internal reasoning, including
        the thinking-block delimiter tokens.

        Reflects the raw reasoning the model produced, not the (possibly shorter)
        summarized thinking text returned in the response body. It may differ from the model's exact
        generation count by a small number of tokens. Always ≤ `output_tokens`;
        `output_tokens - thinking_tokens` approximates the non-reasoning output.

        default: 0, minimum: 0

    - `server_tool_use: BetaServerToolUsage or null`

      The number of server tool requests.

      - `web_fetch_requests: number`

        The number of web fetch tool requests.

        default: 0, minimum: 0

      - `web_search_requests: number`

        The number of web search tool requests.

        default: 0, minimum: 0

  - `input_transformations: optional array of BetaInputTransformation or null`

    Changes the API made to the request's input before showing it to the model,
    and blocks that failed a binding check but were left unchanged: one entry per
    block, in request order. Two entry types today. `thinking_dropped` — a
    `thinking`, `redacted_thinking` or `connector_text` block from the request's
    `messages` that was removed from the prompt instead of being shown to the
    model because it failed a binding check. `thinking_mismatch_allowed` — a
    `thinking` or `redacted_thinking` block that failed the conversation check
    (the conversation before it differs from the one it was created in, or it
    carries no record of one on a model that requires it) and was shown to the
    model all the same, because that check is not enforced for this request.
    More entry types may be added over time; ignore types you do not recognize.

    Requires `anthropic-beta: thinking-binding-controls-2026-08-01`. With this
    header, models that support extended thinking always return this array, even
    if it's empty (`[]`). Without the header, the API can still remove blocks but
    won't report them. Removed blocks don't count toward `usage.input_tokens`;
    blocks left in place do. When streaming, the array arrives in `message_start`.
    If a `message_delta` event sends the array again, use the last copy. After a
    mid-stream server-side model fallback, that copy lists the entries for the
    model that served the response.

    - `BetaThinkingDroppedInputTransformation object`

      - `type: "thinking_dropped"`

        Always `thinking_dropped` for this entry type.

        default: thinking_dropped

      - `path: string`

        Where the removed block was in your request, as `messages.{i}.content.{j}`:
        `i` indexes the `messages` array you sent and `j` that message's `content`
        array — the same form error messages use.

      - `reason: "model_binding_mismatch" or "prefix_binding_mismatch" or "organization_binding_mismatch" or "end_user_binding_mismatch"`

        Which binding check removed the block: `model_binding_mismatch` — it was
        created by a model whose reasoning the requested model may not read;
        `prefix_binding_mismatch` — the conversation before it differs from the
        conversation it was created in (the rest of that turn's consecutive thinking
        blocks are removed with it, each with this reason);
        `organization_binding_mismatch` — it was created under a different
        organization (an Anthropic organization, AWS account or Google Cloud project)
        and this organization is not one of its additional organizations;
        `end_user_binding_mismatch` — it was created for a different end user, or
        was removed by the consumer-organization binding. A block that would fail
        several checks reports one reason, in this order of precedence:
        `organization_binding_mismatch`, `end_user_binding_mismatch`,
        `model_binding_mismatch`, `prefix_binding_mismatch`.

        - `"model_binding_mismatch"`

        - `"prefix_binding_mismatch"`

        - `"organization_binding_mismatch"`

        - `"end_user_binding_mismatch"`

    - `BetaThinkingMismatchAllowedInputTransformation object`

      - `type: "thinking_mismatch_allowed"`

        Always `thinking_mismatch_allowed` for this entry type.

        default: thinking_mismatch_allowed

      - `path: string`

        Where the block is in your request, as `messages.{i}.content.{j}`:
        `i` indexes the `messages` array you sent and `j` that message's `content`
        array — the same form error messages use.

      - `reason: "model_binding_mismatch" or "prefix_binding_mismatch" or "organization_binding_mismatch" or "end_user_binding_mismatch"`

        Which binding check the block failed; the block was shown to the model all
        the same. Always `prefix_binding_mismatch` today — the conversation before
        the block differs from the conversation it was created in, or the block
        carries no record of one on a model that requires it. Were the check
        enforced for this request, the block would have been removed or the request
        rejected (`thinking.block_binding.prefix_mismatch_behavior`). A removal also
        takes the rest of that turn's consecutive thinking blocks, whereas here each
        block is checked on its own, so `thinking_mismatch_allowed` entries are a
        lower bound on what enforcement would remove.

        - `"model_binding_mismatch"`

        - `"prefix_binding_mismatch"`

        - `"organization_binding_mismatch"`

        - `"end_user_binding_mismatch"`

### Beta Raw Message Start Event

- `BetaRawMessageStartEvent object`

  - `type: "message_start"`

    default: message_start

  - `message: BetaMessage`

    - `type: "message"`

      Object type.

      For Messages, this is always `"message"`.

      default: message

    - `id: string`

      Unique object identifier.

      The format and length of IDs may change over time.

    - `container: BetaContainer or null`

      Information about the container used in this request.

      This will be non-null if a container tool (e.g. code execution) was used.

      - `id: string`

        Identifier for the container used in this request

      - `expires_at: string`

        The time at which the container will expire.

        format: date-time

      - `skills: array of BetaContainerSkill or null`

        Skills loaded in the container

        - `type: "anthropic" or "custom"`

          Type of skill - either 'anthropic' (built-in) or 'custom' (user-defined)

          - `"anthropic"`

          - `"custom"`

        - `skill_id: string`

          Skill ID

          minLength: 1, maxLength: 64

        - `version: string`

          The resolved version: a skill version ID for custom skills.

          minLength: 1, maxLength: 64

    - `content: array of BetaContentBlock`

      Content generated by the model.

      This is an array of content blocks, each of which has a `type` that determines its shape.

      Example:

      ```json
      [{"type": "text", "text": "Hi, I'm Claude."}]
      ```

      If the request input `messages` ended with an `assistant` turn, then the response `content` will continue directly from that last turn. You can use this to constrain the model's output.

      For example, if the input `messages` were:

      ```json
      [
        {"role": "user", "content": "What's the Greek name for Sun? (A) Sol (B) Helios (C) Sun"},
        {"role": "assistant", "content": "The best answer is ("}
      ]
      ```

      Then the response `content` might be:

      ```json
      [{"type": "text", "text": "B)"}]
      ```

      - `BetaTextBlock object`

        - `type: "text"`

          default: text

        - `citations: array of BetaTextCitation or null`

          Citations supporting the text block.

          The type of citation returned will depend on the type of document being cited. Citing a PDF results in `page_location`, plain text results in `char_location`, and content document results in `content_block_location`.

          - `BetaCitationCharLocation object`

            - `type: "char_location"`

              default: char_location

            - `cited_text: string`

            - `document_index: number`

              minimum: 0

            - `document_title: string or null`

            - `end_char_index: number`

            - `file_id: string or null`

            - `start_char_index: number`

              minimum: 0

          - `BetaCitationPageLocation object`

            - `type: "page_location"`

              default: page_location

            - `cited_text: string`

            - `document_index: number`

              minimum: 0

            - `document_title: string or null`

            - `end_page_number: number`

            - `file_id: string or null`

            - `start_page_number: number`

              minimum: 1

          - `BetaCitationContentBlockLocation object`

            - `type: "content_block_location"`

              default: content_block_location

            - `cited_text: string`

              The full text of the cited block range, concatenated.

              Always equals the contents of `content[start_block_index:end_block_index]` joined together. The text block is the minimal citable unit; this field is never a substring of a single block. Not counted toward output tokens, and not counted toward input tokens when sent back in subsequent turns.

            - `document_index: number`

              minimum: 0

            - `document_title: string or null`

            - `end_block_index: number`

              Exclusive 0-based end index of the cited block range in the source's `content` array.

              Always greater than `start_block_index`; a single-block citation has `end_block_index = start_block_index + 1`.

            - `file_id: string or null`

            - `start_block_index: number`

              0-based index of the first cited block in the source's `content` array.

              minimum: 0

          - `BetaCitationsWebSearchResultLocation object`

            - `type: "web_search_result_location"`

              default: web_search_result_location

            - `cited_text: string`

            - `encrypted_index: string`

            - `title: string or null`

              maxLength: 512

            - `url: string`

          - `BetaCitationSearchResultLocation object`

            - `type: "search_result_location"`

              default: search_result_location

            - `cited_text: string`

              The full text of the cited block range, concatenated.

              Always equals the contents of `content[start_block_index:end_block_index]` joined together. The text block is the minimal citable unit; this field is never a substring of a single block. Not counted toward output tokens, and not counted toward input tokens when sent back in subsequent turns.

            - `end_block_index: number`

              Exclusive 0-based end index of the cited block range in the source's `content` array.

              Always greater than `start_block_index`; a single-block citation has `end_block_index = start_block_index + 1`.

            - `search_result_index: number`

              0-based index of the cited search result among all `search_result` content blocks in the request, in the order they appear across messages and tool results.

              Counted separately from `document_index`; server-side web search results are not included in this count.

              minimum: 0

            - `source: string`

            - `start_block_index: number`

              0-based index of the first cited block in the source's `content` array.

              minimum: 0

            - `title: string or null`

        - `text: string`

      - `BetaThinkingBlock object`

        - `type: "thinking"`

          default: thinking

        - `signature: string`

          A value used to verify that this thinking block was generated by Claude when it is passed back to the API.

          This is an opaque field and should not be interpreted or parsed. When passing thinking blocks back to the API (required when using tools with extended thinking), pass them back exactly as received, with this field intact.

          See [extended thinking](https://platform.claude.com/docs/en/build-with-claude/extended-thinking?sdk=http) for details.

        - `thinking: string`

          The text of Claude's thinking process for this block.

      - `BetaRedactedThinkingBlock object`

        - `type: "redacted_thinking"`

          default: redacted_thinking

        - `data: string`

          The contents of this redacted thinking block, returned when portions of the model's thinking were safety-redacted. This field is opaque and encrypted, with no readable content.

          Pass `redacted_thinking` blocks back to the API unchanged when continuing a multi-turn conversation.

          See [extended thinking](https://platform.claude.com/docs/en/build-with-claude/extended-thinking?sdk=http#redacted-thinking-blocks) for details.

      - `BetaToolUseBlock object`

        - `type: "tool_use"`

          default: tool_use

        - `id: string`

          pattern: ^[a-zA-Z0-9_-]+$

        - `input: map[unknown]`

        - `name: string`

          minLength: 1

        - `caller: optional BetaDirectCaller or BetaServerToolCaller or BetaServerToolCaller20260120`

          - `BetaDirectCaller object`

            Tool invocation directly from the model.

            - `type: "direct"`

          - `BetaServerToolCaller object`

            Tool invocation generated by a server-side tool.

            - `type: "code_execution_20250825"`

            - `tool_id: string`

              pattern: ^srvtoolu_[a-zA-Z0-9_]+$

          - `BetaServerToolCaller20260120 object`

            - `type: "code_execution_20260120"`

            - `tool_id: string`

              pattern: ^srvtoolu_[a-zA-Z0-9_]+$

        - `toolset_name: optional string or null`

          For a toolset member tool_use, the toolset family.

          minLength: 1, maxLength: 64, pattern: ^[a-zA-Z0-9_-]+$

      - `BetaServerToolUseBlock object`

        - `type: "server_tool_use"`

          default: server_tool_use

        - `id: string`

          pattern: ^srvtoolu_[a-zA-Z0-9_]+$

        - `input: map[unknown]`

        - `name: "advisor" or "web_search" or "web_fetch" or 5 more`

          - `"advisor"`

          - `"web_search"`

          - `"web_fetch"`

          - `"code_execution"`

          - `"bash_code_execution"`

          - `"text_editor_code_execution"`

          - `"tool_search_tool_regex"`

          - `"tool_search_tool_bm25"`

        - `caller: optional BetaDirectCaller or BetaServerToolCaller or BetaServerToolCaller20260120`

          - `BetaDirectCaller object`

            Tool invocation directly from the model.

          - `BetaServerToolCaller object`

            Tool invocation generated by a server-side tool.

          - `BetaServerToolCaller20260120 object`

      - `BetaWebSearchToolResultBlock object`

        - `type: "web_search_tool_result"`

          default: web_search_tool_result

        - `content: BetaWebSearchToolResultBlockContent`

          - `BetaWebSearchToolResultErrorObject object`

            - `type: "web_search_tool_result_error"`

              default: web_search_tool_result_error

            - `error_code: BetaWebSearchToolResultErrorCode`

              - `"invalid_tool_input"`

              - `"unavailable"`

              - `"max_uses_exceeded"`

              - `"too_many_requests"`

              - `"query_too_long"`

              - `"request_too_large"`

          - `array of BetaWebSearchResultBlock`

            - `type: "web_search_result"`

              default: web_search_result

            - `encrypted_content: string`

            - `page_age: string or null`

            - `title: string`

            - `url: string`

        - `tool_use_id: string`

          pattern: ^srvtoolu_[a-zA-Z0-9_]+$

        - `caller: optional BetaDirectCaller or BetaServerToolCaller or BetaServerToolCaller20260120`

          - `BetaDirectCaller object`

            Tool invocation directly from the model.

          - `BetaServerToolCaller object`

            Tool invocation generated by a server-side tool.

          - `BetaServerToolCaller20260120 object`

      - `BetaWebFetchToolResultBlock object`

        - `type: "web_fetch_tool_result"`

          default: web_fetch_tool_result

        - `content: BetaWebFetchToolResultErrorBlock or BetaWebFetchBlock`

          - `BetaWebFetchToolResultErrorBlock object`

            - `type: "web_fetch_tool_result_error"`

              default: web_fetch_tool_result_error

            - `error_code: BetaWebFetchToolResultErrorCode`

              - `"invalid_tool_input"`

              - `"url_too_long"`

              - `"url_not_allowed"`

              - `"url_not_in_prior_context"`

              - `"url_not_accessible"`

              - `"unsupported_content_type"`

              - `"too_many_requests"`

              - `"max_uses_exceeded"`

              - `"unavailable"`

              - `"content_too_large"`

          - `BetaWebFetchBlock object`

            - `type: "web_fetch_result"`

              default: web_fetch_result

            - `content: BetaDocumentBlock`

              - `type: "document"`

                default: document

              - `citations: BetaCitationConfig or null`

                Citation configuration for the document

                - `enabled: boolean`

                  default: false

              - `source: BetaBase64PDFSource or BetaPlainTextSource`

                - `BetaBase64PDFSource object`

                  - `type: "base64"`

                  - `data: string`

                    format: byte

                  - `media_type: "application/pdf"`

                - `BetaPlainTextSource object`

                  - `type: "text"`

                  - `data: string`

                  - `media_type: "text/plain"`

              - `title: string or null`

                The title of the document

            - `retrieved_at: string or null`

              ISO 8601 timestamp when the content was retrieved

            - `url: string`

              Fetched content URL

        - `tool_use_id: string`

          pattern: ^srvtoolu_[a-zA-Z0-9_]+$

        - `caller: optional BetaDirectCaller or BetaServerToolCaller or BetaServerToolCaller20260120`

          - `BetaDirectCaller object`

            Tool invocation directly from the model.

          - `BetaServerToolCaller object`

            Tool invocation generated by a server-side tool.

          - `BetaServerToolCaller20260120 object`

      - `BetaAdvisorToolResultBlock object`

        - `type: "advisor_tool_result"`

          default: advisor_tool_result

        - `content: BetaAdvisorToolResultErrorObject or BetaAdvisorResultBlock or BetaAdvisorRedactedResultBlock`

          - `BetaAdvisorToolResultErrorObject object`

            - `type: "advisor_tool_result_error"`

              default: advisor_tool_result_error

            - `error_code: "max_uses_exceeded" or "prompt_too_long" or "too_many_requests" or 4 more`

              - `"max_uses_exceeded"`

              - `"prompt_too_long"`

              - `"too_many_requests"`

              - `"overloaded"`

              - `"unavailable"`

              - `"execution_time_exceeded"`

              - `"model_not_found"`

          - `BetaAdvisorResultBlock object`

            - `type: "advisor_result"`

              default: advisor_result

            - `stop_reason: string or null`

              The advisor sub-inference's stop reason (same values as the top-level message `stop_reason`). `max_tokens` indicates the advisor's output was truncated at the tool's `max_tokens` value or the advisor model's policy cap.

            - `text: string`

          - `BetaAdvisorRedactedResultBlock object`

            - `type: "advisor_redacted_result"`

              default: advisor_redacted_result

            - `encrypted_content: string`

              Opaque blob containing the advisor's output. Round-trip verbatim; do not inspect or modify.

            - `stop_reason: string or null`

              The advisor sub-inference's stop reason (same values as the top-level message `stop_reason`).

        - `tool_use_id: string`

          pattern: ^srvtoolu_[a-zA-Z0-9_]+$

      - `BetaCodeExecutionToolResultBlock object`

        - `type: "code_execution_tool_result"`

          default: code_execution_tool_result

        - `content: BetaCodeExecutionToolResultBlockContent`

          - `BetaCodeExecutionToolResultErrorObject object`

            - `type: "code_execution_tool_result_error"`

              default: code_execution_tool_result_error

            - `error_code: BetaCodeExecutionToolResultErrorCode`

              - `"invalid_tool_input"`

              - `"unavailable"`

              - `"too_many_requests"`

              - `"execution_time_exceeded"`

          - `BetaCodeExecutionResultBlock object`

            - `type: "code_execution_result"`

              default: code_execution_result

            - `content: array of BetaCodeExecutionOutputBlock`

              - `type: "code_execution_output"`

                default: code_execution_output

              - `file_id: string`

            - `return_code: number`

            - `stderr: string`

            - `stdout: string`

          - `BetaEncryptedCodeExecutionResultBlock object`

            The output and exit code of Python code that Claude ran with the code execution tool, with standard output in encrypted form.

            The API returns this block in place of `code_execution_result` when the code called the web search tool.

            See the [programmatic tool calling guide](https://platform.claude.com/docs/en/agents-and-tools/tool-use/programmatic-tool-calling?sdk=http) to learn more about programmatic tool calling.

            - `type: "encrypted_code_execution_result"`

              default: encrypted_code_execution_result

            - `content: array of BetaCodeExecutionOutputBlock`

              - `type: "code_execution_output"`

                default: code_execution_output

              - `file_id: string`

            - `encrypted_stdout: string`

            - `return_code: number`

            - `stderr: string`

        - `tool_use_id: string`

          pattern: ^srvtoolu_[a-zA-Z0-9_]+$

      - `BetaBashCodeExecutionToolResultBlock object`

        - `type: "bash_code_execution_tool_result"`

          default: bash_code_execution_tool_result

        - `content: BetaBashCodeExecutionToolResultErrorObject or BetaBashCodeExecutionResultBlock`

          - `BetaBashCodeExecutionToolResultErrorObject object`

            - `type: "bash_code_execution_tool_result_error"`

              default: bash_code_execution_tool_result_error

            - `error_code: "invalid_tool_input" or "unavailable" or "too_many_requests" or 2 more`

              - `"invalid_tool_input"`

              - `"unavailable"`

              - `"too_many_requests"`

              - `"execution_time_exceeded"`

              - `"output_file_too_large"`

          - `BetaBashCodeExecutionResultBlock object`

            - `type: "bash_code_execution_result"`

              default: bash_code_execution_result

            - `content: array of BetaBashCodeExecutionOutputBlock`

              - `type: "bash_code_execution_output"`

                default: bash_code_execution_output

              - `file_id: string`

            - `return_code: number`

            - `stderr: string`

            - `stdout: string`

        - `tool_use_id: string`

          pattern: ^srvtoolu_[a-zA-Z0-9_]+$

      - `BetaTextEditorCodeExecutionToolResultBlock object`

        - `type: "text_editor_code_execution_tool_result"`

          default: text_editor_code_execution_tool_result

        - `content: BetaTextEditorCodeExecutionToolResultErrorObject or BetaTextEditorCodeExecutionViewResultBlock or BetaTextEditorCodeExecutionCreateResultBlock or BetaTextEditorCodeExecutionStrReplaceResultBlock`

          - `BetaTextEditorCodeExecutionToolResultErrorObject object`

            - `type: "text_editor_code_execution_tool_result_error"`

              default: text_editor_code_execution_tool_result_error

            - `error_code: "invalid_tool_input" or "unavailable" or "too_many_requests" or 2 more`

              - `"invalid_tool_input"`

              - `"unavailable"`

              - `"too_many_requests"`

              - `"execution_time_exceeded"`

              - `"file_not_found"`

            - `error_message: string or null`

          - `BetaTextEditorCodeExecutionViewResultBlock object`

            - `type: "text_editor_code_execution_view_result"`

              default: text_editor_code_execution_view_result

            - `content: string`

            - `file_type: "text" or "image" or "pdf"`

              - `"text"`

              - `"image"`

              - `"pdf"`

            - `num_lines: number or null`

            - `start_line: number or null`

            - `total_lines: number or null`

          - `BetaTextEditorCodeExecutionCreateResultBlock object`

            - `type: "text_editor_code_execution_create_result"`

              default: text_editor_code_execution_create_result

            - `is_file_update: boolean`

          - `BetaTextEditorCodeExecutionStrReplaceResultBlock object`

            - `type: "text_editor_code_execution_str_replace_result"`

              default: text_editor_code_execution_str_replace_result

            - `lines: array of string or null`

            - `new_lines: number or null`

            - `new_start: number or null`

            - `old_lines: number or null`

            - `old_start: number or null`

        - `tool_use_id: string`

          pattern: ^srvtoolu_[a-zA-Z0-9_]+$

      - `BetaToolSearchToolResultBlock object`

        - `type: "tool_search_tool_result"`

          default: tool_search_tool_result

        - `content: BetaToolSearchToolResultErrorObject or BetaToolSearchToolSearchResultBlock`

          - `BetaToolSearchToolResultErrorObject object`

            - `type: "tool_search_tool_result_error"`

              default: tool_search_tool_result_error

            - `error_code: "invalid_tool_input" or "unavailable" or "too_many_requests" or "execution_time_exceeded"`

              - `"invalid_tool_input"`

              - `"unavailable"`

              - `"too_many_requests"`

              - `"execution_time_exceeded"`

            - `error_message: string or null`

          - `BetaToolSearchToolSearchResultBlock object`

            - `type: "tool_search_tool_search_result"`

              default: tool_search_tool_search_result

            - `tool_references: array of BetaToolReferenceBlock`

              - `type: "tool_reference"`

                default: tool_reference

              - `tool_name: string`

                minLength: 1, maxLength: 256, pattern: ^[a-zA-Z0-9_-]{1,256}$

        - `tool_use_id: string`

          pattern: ^srvtoolu_[a-zA-Z0-9_]+$

      - `BetaMCPToolUseBlock object`

        - `type: "mcp_tool_use"`

          default: mcp_tool_use

        - `id: string`

          pattern: ^[a-zA-Z0-9_-]+$

        - `input: map[unknown]`

        - `name: string`

          The name of the MCP tool

        - `server_name: string`

          The name of the MCP server

      - `BetaMCPToolResultBlock object`

        - `type: "mcp_tool_result"`

          default: mcp_tool_result

        - `content: string or array of BetaMCPToolResultContent`

          - `string`

          - `BetaMCPToolResultBlockContent = array of BetaMCPToolResultContent`

            - `BetaTextBlock object`

            - `BetaMCPToolResultImageBlock object`

              An image that an MCP tool returned. A `text` block takes the place of an image that is left out.

              - `type: "image"`

                default: image

              - `source: BetaBase64ImageSource`

                The image's media type and base64 data.

                - `BetaBase64ImageSource object`

                  - `type: "base64"`

                  - `data: string`

                    format: byte

                  - `media_type: "image/jpeg" or "image/png" or "image/gif" or "image/webp"`

                    - `"image/jpeg"`

                    - `"image/png"`

                    - `"image/gif"`

                    - `"image/webp"`

        - `is_error: boolean`

          default: false

        - `tool_use_id: string`

          pattern: ^[a-zA-Z0-9_-]+$

      - `BetaContainerUploadBlock object`

        Response model for a file uploaded to the container.

        - `type: "container_upload"`

          default: container_upload

        - `file_id: string`

      - `BetaCompactionBlock object`

        A summary that stands in for the messages it summarizes.

        A block that carries a `signature` (the compact-2026-09-04 beta) never has
        null content. A block without a `signature` has null content when no
        summary was produced. A block with null content can be sent back as
        returned, and the server ignores it.

        - `type: "compaction"`

          default: compaction

        - `content: string or null`

          The summary text, or null when no summary was produced. Never null on a block that carries a `signature`.

        - `encrypted_content: string or null`

          Opaque metadata from prior compaction, to be round-tripped verbatim

        - `signature: optional string or null`

          Signature over the summary, to be sent back with the block verbatim

        - `tool_changes: optional array of BetaResponseToolAdditionBlock or BetaResponseToolRemovalBlock or null`

          Under compact-2026-09-04, the `tool_addition` and `tool_removal` blocks that take the request's `tools` to the tool set in effect when the summarized messages end. Absent, never `[]`, when those messages held no tool block or the server did not record the changes. The request's `tools` then apply after the summary, and a caller that still needs the changes sends them itself in a `role: "system"` message after the block. Send the block back unchanged. `null` and `[]` sent back mean absent.

          - `BetaResponseToolAdditionBlock object`

            An entry of a `compaction` block's `tool_changes`: a tool the
            compacted range made available, as a reference to a `tools` entry or
            MCP toolset, or as the tool definition in effect at the end of the
            range, by value. Send it back unchanged.

            - `type: "tool_addition"`

              default: tool_addition

            - `tool: BetaResponseToolChangeToolReference or BetaResponseToolChangeMCPToolReference or BetaResponseToolChangeMCPToolsetReference or BetaToolChangeToolDefinition`

              The tool made available: a reference to a `tools` entry or MCP toolset, or a `tool_definition` carrying the definition by value.

              - `BetaResponseToolChangeToolReference object`

                Reference to a single tool, by the name the model uses to call it, as
                a `compaction` block's `tool_changes` entry reports it: a tool
                declared in `tools` or defined by an earlier `tool_addition` block.
                Send it back unchanged with the block.

                - `type: "tool_reference"`

                  default: tool_reference

                - `name: string`

              - `BetaResponseToolChangeMCPToolReference object`

                Reference to a single MCP tool, by its server and its name on that
                server, as a `compaction` block's `tool_changes` entry reports it.
                Send it back unchanged with the block.

                - `type: "mcp_tool_reference"`

                  default: mcp_tool_reference

                - `name: string`

                - `server_name: string`

              - `BetaResponseToolChangeMCPToolsetReference object`

                Reference to every tool in the named MCP server's toolset, as a
                `compaction` block's `tool_changes` entry reports it. Send it back
                unchanged with the block.

                - `type: "mcp_toolset_reference"`

                  default: mcp_toolset_reference

                - `server_name: string`

              - `BetaToolChangeToolDefinition object`

                A tool defined by value, as a `compaction` block's `tool_changes` entry
                reports it: `definition` is the tool's definition as it was sent, in the
                form of a `tools` entry, without `cache_control`. Send it back unchanged
                with the block.

                - `type: "tool_definition"`

                  default: tool_definition

                - `definition: BetaResponseToolUnion`

                  - `BetaResponseTool object`

                    A custom tool definition, as sent.

                    - `type: optional "custom" or null`

                    - `input_schema: BetaResponseToolInputSchema`

                      [JSON schema](https://json-schema.org/draft/2020-12) for this tool's input.

                      This defines the shape of the `input` that your tool accepts and that the model will produce.

                      - `type: "object"`

                      - `properties: optional map[unknown] or null`

                      - `required: optional array of string or null`

                    - `name: string`

                      Name of the tool.

                      This is how the tool will be called by the model and in `tool_use` blocks.

                      minLength: 1, maxLength: 128, pattern: ^[a-zA-Z0-9_-]{1,128}$

                    - `allowed_callers: optional array of "direct" or "code_execution_20250825" or "code_execution_20260120" or "code_execution_20260521"`

                      - `"direct"`

                      - `"code_execution_20250825"`

                      - `"code_execution_20260120"`

                      - `"code_execution_20260521"`

                    - `defer_loading: optional boolean`

                      If true, tool will not be included in initial system prompt. Only loaded when returned via tool_reference from tool search.

                    - `description: optional string`

                      Description of what this tool does.

                      Tool descriptions should be as detailed as possible. The more information that the model has about what the tool is and how to use it, the better it will perform. You can use natural language descriptions to reinforce important aspects of the tool input JSON schema.

                    - `eager_input_streaming: optional boolean or null`

                      Enable eager input streaming for this tool. When true, tool input parameters will be streamed incrementally as they are generated, and types will be inferred on-the-fly rather than buffering the full JSON output. When false, streaming is disabled for this tool even if the fine-grained-tool-streaming beta is active. When null (default), uses the default behavior based on beta headers.

                    - `input_examples: optional array of map[unknown]`

                    - `strict: optional boolean`

                      When true, guarantees schema validation on tool names and inputs

                  - `BetaToolBash20241022 object`

                    - `type: "bash_20241022"`

                    - `name: "bash"`

                      Name of the tool.

                      This is how the tool will be called by the model and in `tool_use` blocks.

                    - `allowed_callers: optional array of "direct" or "code_execution_20250825" or "code_execution_20260120" or "code_execution_20260521"`

                      - `"direct"`

                      - `"code_execution_20250825"`

                      - `"code_execution_20260120"`

                      - `"code_execution_20260521"`

                    - `cache_control: optional BetaCacheControlEphemeral or null`

                      Create a cache control breakpoint at this content block.

                      - `type: "ephemeral"`

                      - `ttl: optional "5m" or "1h"`

                        The time-to-live for the cache control breakpoint.

                        This may be one the following values:

                        - `5m`: 5 minutes
                        - `1h`: 1 hour

                        Defaults to `5m`. See [prompt caching pricing](https://platform.claude.com/docs/en/build-with-claude/prompt-caching?sdk=http) for details.

                        - `"5m"`

                        - `"1h"`

                    - `defer_loading: optional boolean`

                      If true, tool will not be included in initial system prompt. Only loaded when returned via tool_reference from tool search.

                    - `input_examples: optional array of map[unknown]`

                    - `strict: optional boolean`

                      When true, guarantees schema validation on tool names and inputs

                  - `BetaToolBash20250124 object`

                    - `type: "bash_20250124"`

                    - `name: "bash"`

                      Name of the tool.

                      This is how the tool will be called by the model and in `tool_use` blocks.

                    - `allowed_callers: optional array of "direct" or "code_execution_20250825" or "code_execution_20260120" or "code_execution_20260521"`

                      - `"direct"`

                      - `"code_execution_20250825"`

                      - `"code_execution_20260120"`

                      - `"code_execution_20260521"`

                    - `cache_control: optional BetaCacheControlEphemeral or null`

                      Create a cache control breakpoint at this content block.

                    - `defer_loading: optional boolean`

                      If true, tool will not be included in initial system prompt. Only loaded when returned via tool_reference from tool search.

                    - `input_examples: optional array of map[unknown]`

                    - `strict: optional boolean`

                      When true, guarantees schema validation on tool names and inputs

                  - `BetaCodeExecutionTool20250522 object`

                    - `type: "code_execution_20250522"`

                    - `name: "code_execution"`

                      Name of the tool.

                      This is how the tool will be called by the model and in `tool_use` blocks.

                    - `allowed_callers: optional array of "direct" or "code_execution_20250825" or "code_execution_20260120" or "code_execution_20260521"`

                      - `"direct"`

                      - `"code_execution_20250825"`

                      - `"code_execution_20260120"`

                      - `"code_execution_20260521"`

                    - `cache_control: optional BetaCacheControlEphemeral or null`

                      Create a cache control breakpoint at this content block.

                    - `defer_loading: optional boolean`

                      If true, tool will not be included in initial system prompt. Only loaded when returned via tool_reference from tool search.

                    - `strict: optional boolean`

                      When true, guarantees schema validation on tool names and inputs

                  - `BetaCodeExecutionTool20250825 object`

                    - `type: "code_execution_20250825"`

                    - `name: "code_execution"`

                      Name of the tool.

                      This is how the tool will be called by the model and in `tool_use` blocks.

                    - `allowed_callers: optional array of "direct" or "code_execution_20250825" or "code_execution_20260120" or "code_execution_20260521"`

                      - `"direct"`

                      - `"code_execution_20250825"`

                      - `"code_execution_20260120"`

                      - `"code_execution_20260521"`

                    - `cache_control: optional BetaCacheControlEphemeral or null`

                      Create a cache control breakpoint at this content block.

                    - `defer_loading: optional boolean`

                      If true, tool will not be included in initial system prompt. Only loaded when returned via tool_reference from tool search.

                    - `strict: optional boolean`

                      When true, guarantees schema validation on tool names and inputs

                  - `BetaCodeExecutionTool20260120 object`

                    A `tools` entry for the code execution tool, version `code_execution_20260120`. It adds REPL state persistence to version `code_execution_20250825`.

                    REPL state persistence applies with programmatic tool calling. With it, the Python interpreter state, such as variable bindings, persists across requests that reuse the container.

                    See the [code execution tool guide](https://platform.claude.com/docs/en/agents-and-tools/tool-use/code-execution-tool?sdk=http#tool-versions) to learn what each tool version adds.

                    - `type: "code_execution_20260120"`

                    - `name: "code_execution"`

                      Name of the tool.

                      This is how the tool will be called by the model and in `tool_use` blocks.

                    - `allowed_callers: optional array of "direct" or "code_execution_20250825" or "code_execution_20260120" or "code_execution_20260521"`

                      - `"direct"`

                      - `"code_execution_20250825"`

                      - `"code_execution_20260120"`

                      - `"code_execution_20260521"`

                    - `cache_control: optional BetaCacheControlEphemeral or null`

                      Create a cache control breakpoint at this content block.

                    - `defer_loading: optional boolean`

                      If true, tool will not be included in initial system prompt. Only loaded when returned via tool_reference from tool search.

                    - `strict: optional boolean`

                      When true, guarantees schema validation on tool names and inputs

                  - `BetaCodeExecutionTool20260521 object`

                    Code execution tool with REPL state persistence.

                    - `type: "code_execution_20260521"`

                    - `name: "code_execution"`

                      Name of the tool.

                      This is how the tool will be called by the model and in `tool_use` blocks.

                    - `allowed_callers: optional array of "direct" or "code_execution_20250825" or "code_execution_20260120" or "code_execution_20260521"`

                      - `"direct"`

                      - `"code_execution_20250825"`

                      - `"code_execution_20260120"`

                      - `"code_execution_20260521"`

                    - `cache_control: optional BetaCacheControlEphemeral or null`

                      Create a cache control breakpoint at this content block.

                    - `defer_loading: optional boolean`

                      If true, tool will not be included in initial system prompt. Only loaded when returned via tool_reference from tool search.

                    - `strict: optional boolean`

                      When true, guarantees schema validation on tool names and inputs

                  - `BetaBrowserToolset20260801 object`

                    The browser toolset: a single `tools[]` entry (carrying no
                    `name`) that declares the browser tool family. The model is served
                    the family's tool with any members disabled via `configs` removed
                    from its schema.

                    - `type: "browser_toolset_20260801"`

                    - `cache_control: optional BetaCacheControlEphemeral or null`

                      Create a cache control breakpoint at this content block.

                    - `configs: optional BetaBrowserToolsetConfigs or null`

                      Sparse per-member overrides, keyed by member name. Absent, null, and {} are equivalent; a member's defaults apply wherever its key is absent.

                      - `type: optional BetaBrowserTypeConfig or null`

                        `type`'s config overrides.

                        - `defer_loading: optional boolean or null`

                          Defer loading for this member. Must resolve to the same value on every enabled member of the toolset.

                        - `enabled: optional boolean or null`

                          Whether this member is offered to the model. Default is per member, per the toolset's documentation. A member whose enabled resolves false is withheld from the served schema.

                      - `close_tab: optional BetaBrowserCloseTabConfig or null`

                        `close_tab`'s config overrides.

                        - `defer_loading: optional boolean or null`

                          Defer loading for this member. Must resolve to the same value on every enabled member of the toolset.

                        - `enabled: optional boolean or null`

                          Whether this member is offered to the model. Default is per member, per the toolset's documentation. A member whose enabled resolves false is withheld from the served schema.

                      - `double_click: optional BetaBrowserDoubleClickConfig or null`

                        `double_click`'s config overrides.

                        - `defer_loading: optional boolean or null`

                          Defer loading for this member. Must resolve to the same value on every enabled member of the toolset.

                        - `enabled: optional boolean or null`

                          Whether this member is offered to the model. Default is per member, per the toolset's documentation. A member whose enabled resolves false is withheld from the served schema.

                      - `file_upload: optional BetaBrowserFileUploadConfig or null`

                        `file_upload`'s config overrides.

                        - `defer_loading: optional boolean or null`

                          Defer loading for this member. Must resolve to the same value on every enabled member of the toolset.

                        - `enabled: optional boolean or null`

                          Whether this member is offered to the model. Default is per member, per the toolset's documentation. A member whose enabled resolves false is withheld from the served schema.

                      - `find: optional BetaBrowserFindConfig or null`

                        `find`'s config overrides.

                        - `defer_loading: optional boolean or null`

                          Defer loading for this member. Must resolve to the same value on every enabled member of the toolset.

                        - `enabled: optional boolean or null`

                          Whether this member is offered to the model. Default is per member, per the toolset's documentation. A member whose enabled resolves false is withheld from the served schema.

                      - `form_input: optional BetaBrowserFormInputConfig or null`

                        `form_input`'s config overrides.

                        - `defer_loading: optional boolean or null`

                          Defer loading for this member. Must resolve to the same value on every enabled member of the toolset.

                        - `enabled: optional boolean or null`

                          Whether this member is offered to the model. Default is per member, per the toolset's documentation. A member whose enabled resolves false is withheld from the served schema.

                      - `get_page_text: optional BetaBrowserGetPageTextConfig or null`

                        `get_page_text`'s config overrides.

                        - `defer_loading: optional boolean or null`

                          Defer loading for this member. Must resolve to the same value on every enabled member of the toolset.

                        - `enabled: optional boolean or null`

                          Whether this member is offered to the model. Default is per member, per the toolset's documentation. A member whose enabled resolves false is withheld from the served schema.

                      - `hold_key: optional BetaBrowserHoldKeyConfig or null`

                        `hold_key`'s config overrides.

                        - `defer_loading: optional boolean or null`

                          Defer loading for this member. Must resolve to the same value on every enabled member of the toolset.

                        - `enabled: optional boolean or null`

                          Whether this member is offered to the model. Default is per member, per the toolset's documentation. A member whose enabled resolves false is withheld from the served schema.

                      - `hover: optional BetaBrowserHoverConfig or null`

                        `hover`'s config overrides.

                        - `defer_loading: optional boolean or null`

                          Defer loading for this member. Must resolve to the same value on every enabled member of the toolset.

                        - `enabled: optional boolean or null`

                          Whether this member is offered to the model. Default is per member, per the toolset's documentation. A member whose enabled resolves false is withheld from the served schema.

                      - `javascript_exec: optional BetaBrowserJavaScriptExecConfig or null`

                        `javascript_exec`'s config overrides.

                        - `defer_loading: optional boolean or null`

                          Defer loading for this member. Must resolve to the same value on every enabled member of the toolset.

                        - `enabled: optional boolean or null`

                          Whether this member is offered to the model. Default is per member, per the toolset's documentation. A member whose enabled resolves false is withheld from the served schema.

                      - `key: optional BetaBrowserKeyConfig or null`

                        `key`'s config overrides.

                        - `defer_loading: optional boolean or null`

                          Defer loading for this member. Must resolve to the same value on every enabled member of the toolset.

                        - `enabled: optional boolean or null`

                          Whether this member is offered to the model. Default is per member, per the toolset's documentation. A member whose enabled resolves false is withheld from the served schema.

                      - `left_click: optional BetaBrowserLeftClickConfig or null`

                        `left_click`'s config overrides.

                        - `defer_loading: optional boolean or null`

                          Defer loading for this member. Must resolve to the same value on every enabled member of the toolset.

                        - `enabled: optional boolean or null`

                          Whether this member is offered to the model. Default is per member, per the toolset's documentation. A member whose enabled resolves false is withheld from the served schema.

                      - `left_click_drag: optional BetaBrowserLeftClickDragConfig or null`

                        `left_click_drag`'s config overrides.

                        - `defer_loading: optional boolean or null`

                          Defer loading for this member. Must resolve to the same value on every enabled member of the toolset.

                        - `enabled: optional boolean or null`

                          Whether this member is offered to the model. Default is per member, per the toolset's documentation. A member whose enabled resolves false is withheld from the served schema.

                      - `left_mouse_down: optional BetaBrowserLeftMouseDownConfig or null`

                        `left_mouse_down`'s config overrides.

                        - `defer_loading: optional boolean or null`

                          Defer loading for this member. Must resolve to the same value on every enabled member of the toolset.

                        - `enabled: optional boolean or null`

                          Whether this member is offered to the model. Default is per member, per the toolset's documentation. A member whose enabled resolves false is withheld from the served schema.

                      - `left_mouse_up: optional BetaBrowserLeftMouseUpConfig or null`

                        `left_mouse_up`'s config overrides.

                        - `defer_loading: optional boolean or null`

                          Defer loading for this member. Must resolve to the same value on every enabled member of the toolset.

                        - `enabled: optional boolean or null`

                          Whether this member is offered to the model. Default is per member, per the toolset's documentation. A member whose enabled resolves false is withheld from the served schema.

                      - `list_tabs: optional BetaBrowserListTabsConfig or null`

                        `list_tabs`'s config overrides.

                        - `defer_loading: optional boolean or null`

                          Defer loading for this member. Must resolve to the same value on every enabled member of the toolset.

                        - `enabled: optional boolean or null`

                          Whether this member is offered to the model. Default is per member, per the toolset's documentation. A member whose enabled resolves false is withheld from the served schema.

                      - `middle_click: optional BetaBrowserMiddleClickConfig or null`

                        `middle_click`'s config overrides.

                        - `defer_loading: optional boolean or null`

                          Defer loading for this member. Must resolve to the same value on every enabled member of the toolset.

                        - `enabled: optional boolean or null`

                          Whether this member is offered to the model. Default is per member, per the toolset's documentation. A member whose enabled resolves false is withheld from the served schema.

                      - `mouse_move: optional BetaBrowserMouseMoveConfig or null`

                        `mouse_move`'s config overrides.

                        - `defer_loading: optional boolean or null`

                          Defer loading for this member. Must resolve to the same value on every enabled member of the toolset.

                        - `enabled: optional boolean or null`

                          Whether this member is offered to the model. Default is per member, per the toolset's documentation. A member whose enabled resolves false is withheld from the served schema.

                      - `navigate: optional BetaBrowserNavigateConfig or null`

                        `navigate`'s config overrides.

                        - `defer_loading: optional boolean or null`

                          Defer loading for this member. Must resolve to the same value on every enabled member of the toolset.

                        - `enabled: optional boolean or null`

                          Whether this member is offered to the model. Default is per member, per the toolset's documentation. A member whose enabled resolves false is withheld from the served schema.

                      - `new_tab: optional BetaBrowserNewTabConfig or null`

                        `new_tab`'s config overrides.

                        - `defer_loading: optional boolean or null`

                          Defer loading for this member. Must resolve to the same value on every enabled member of the toolset.

                        - `enabled: optional boolean or null`

                          Whether this member is offered to the model. Default is per member, per the toolset's documentation. A member whose enabled resolves false is withheld from the served schema.

                      - `read_console: optional BetaBrowserReadConsoleConfig or null`

                        `read_console`'s config overrides.

                        - `defer_loading: optional boolean or null`

                          Defer loading for this member. Must resolve to the same value on every enabled member of the toolset.

                        - `enabled: optional boolean or null`

                          Whether this member is offered to the model. Default is per member, per the toolset's documentation. A member whose enabled resolves false is withheld from the served schema.

                      - `read_network: optional BetaBrowserReadNetworkConfig or null`

                        `read_network`'s config overrides.

                        - `defer_loading: optional boolean or null`

                          Defer loading for this member. Must resolve to the same value on every enabled member of the toolset.

                        - `enabled: optional boolean or null`

                          Whether this member is offered to the model. Default is per member, per the toolset's documentation. A member whose enabled resolves false is withheld from the served schema.

                      - `read_page: optional BetaBrowserReadPageConfig or null`

                        `read_page`'s config overrides.

                        - `defer_loading: optional boolean or null`

                          Defer loading for this member. Must resolve to the same value on every enabled member of the toolset.

                        - `enabled: optional boolean or null`

                          Whether this member is offered to the model. Default is per member, per the toolset's documentation. A member whose enabled resolves false is withheld from the served schema.

                      - `right_click: optional BetaBrowserRightClickConfig or null`

                        `right_click`'s config overrides.

                        - `defer_loading: optional boolean or null`

                          Defer loading for this member. Must resolve to the same value on every enabled member of the toolset.

                        - `enabled: optional boolean or null`

                          Whether this member is offered to the model. Default is per member, per the toolset's documentation. A member whose enabled resolves false is withheld from the served schema.

                      - `screenshot: optional BetaBrowserScreenshotConfig or null`

                        `screenshot`'s config overrides.

                        - `defer_loading: optional boolean or null`

                          Defer loading for this member. Must resolve to the same value on every enabled member of the toolset.

                        - `enabled: optional boolean or null`

                          Whether this member is offered to the model. Default is per member, per the toolset's documentation. A member whose enabled resolves false is withheld from the served schema.

                      - `scroll: optional BetaBrowserScrollConfig or null`

                        `scroll`'s config overrides.

                        - `defer_loading: optional boolean or null`

                          Defer loading for this member. Must resolve to the same value on every enabled member of the toolset.

                        - `enabled: optional boolean or null`

                          Whether this member is offered to the model. Default is per member, per the toolset's documentation. A member whose enabled resolves false is withheld from the served schema.

                      - `scroll_to: optional BetaBrowserScrollToConfig or null`

                        `scroll_to`'s config overrides.

                        - `defer_loading: optional boolean or null`

                          Defer loading for this member. Must resolve to the same value on every enabled member of the toolset.

                        - `enabled: optional boolean or null`

                          Whether this member is offered to the model. Default is per member, per the toolset's documentation. A member whose enabled resolves false is withheld from the served schema.

                      - `switch_tab: optional BetaBrowserSwitchTabConfig or null`

                        `switch_tab`'s config overrides.

                        - `defer_loading: optional boolean or null`

                          Defer loading for this member. Must resolve to the same value on every enabled member of the toolset.

                        - `enabled: optional boolean or null`

                          Whether this member is offered to the model. Default is per member, per the toolset's documentation. A member whose enabled resolves false is withheld from the served schema.

                      - `triple_click: optional BetaBrowserTripleClickConfig or null`

                        `triple_click`'s config overrides.

                        - `defer_loading: optional boolean or null`

                          Defer loading for this member. Must resolve to the same value on every enabled member of the toolset.

                        - `enabled: optional boolean or null`

                          Whether this member is offered to the model. Default is per member, per the toolset's documentation. A member whose enabled resolves false is withheld from the served schema.

                      - `wait: optional BetaBrowserWaitConfig or null`

                        `wait`'s config overrides.

                        - `defer_loading: optional boolean or null`

                          Defer loading for this member. Must resolve to the same value on every enabled member of the toolset.

                        - `enabled: optional boolean or null`

                          Whether this member is offered to the model. Default is per member, per the toolset's documentation. A member whose enabled resolves false is withheld from the served schema.

                      - `zoom: optional BetaBrowserZoomConfig or null`

                        `zoom`'s config overrides.

                        - `defer_loading: optional boolean or null`

                          Defer loading for this member. Must resolve to the same value on every enabled member of the toolset.

                        - `enabled: optional boolean or null`

                          Whether this member is offered to the model. Default is per member, per the toolset's documentation. A member whose enabled resolves false is withheld from the served schema.

                  - `BetaToolComputerUse20241022 object`

                    - `type: "computer_20241022"`

                    - `display_height_px: number`

                      The height of the display in pixels.

                      minimum: 1

                    - `display_width_px: number`

                      The width of the display in pixels.

                      minimum: 1

                    - `name: "computer"`

                      Name of the tool.

                      This is how the tool will be called by the model and in `tool_use` blocks.

                    - `allowed_callers: optional array of "direct" or "code_execution_20250825" or "code_execution_20260120" or "code_execution_20260521"`

                      - `"direct"`

                      - `"code_execution_20250825"`

                      - `"code_execution_20260120"`

                      - `"code_execution_20260521"`

                    - `cache_control: optional BetaCacheControlEphemeral or null`

                      Create a cache control breakpoint at this content block.

                    - `defer_loading: optional boolean`

                      If true, tool will not be included in initial system prompt. Only loaded when returned via tool_reference from tool search.

                    - `display_number: optional number or null`

                      The X11 display number (e.g. 0, 1) for the display.

                      minimum: 0

                    - `input_examples: optional array of map[unknown]`

                    - `strict: optional boolean`

                      When true, guarantees schema validation on tool names and inputs

                  - `BetaMemoryTool20250818 object`

                    - `type: "memory_20250818"`

                    - `name: "memory"`

                      Name of the tool.

                      This is how the tool will be called by the model and in `tool_use` blocks.

                    - `allowed_callers: optional array of "direct" or "code_execution_20250825" or "code_execution_20260120" or "code_execution_20260521"`

                      - `"direct"`

                      - `"code_execution_20250825"`

                      - `"code_execution_20260120"`

                      - `"code_execution_20260521"`

                    - `cache_control: optional BetaCacheControlEphemeral or null`

                      Create a cache control breakpoint at this content block.

                    - `defer_loading: optional boolean`

                      If true, tool will not be included in initial system prompt. Only loaded when returned via tool_reference from tool search.

                    - `input_examples: optional array of map[unknown]`

                    - `strict: optional boolean`

                      When true, guarantees schema validation on tool names and inputs

                  - `BetaToolComputerUse20250124 object`

                    - `type: "computer_20250124"`

                    - `display_height_px: number`

                      The height of the display in pixels.

                      minimum: 1

                    - `display_width_px: number`

                      The width of the display in pixels.

                      minimum: 1

                    - `name: "computer"`

                      Name of the tool.

                      This is how the tool will be called by the model and in `tool_use` blocks.

                    - `allowed_callers: optional array of "direct" or "code_execution_20250825" or "code_execution_20260120" or "code_execution_20260521"`

                      - `"direct"`

                      - `"code_execution_20250825"`

                      - `"code_execution_20260120"`

                      - `"code_execution_20260521"`

                    - `cache_control: optional BetaCacheControlEphemeral or null`

                      Create a cache control breakpoint at this content block.

                    - `defer_loading: optional boolean`

                      If true, tool will not be included in initial system prompt. Only loaded when returned via tool_reference from tool search.

                    - `display_number: optional number or null`

                      The X11 display number (e.g. 0, 1) for the display.

                      minimum: 0

                    - `input_examples: optional array of map[unknown]`

                    - `strict: optional boolean`

                      When true, guarantees schema validation on tool names and inputs

                  - `BetaToolTextEditor20241022 object`

                    - `type: "text_editor_20241022"`

                    - `name: "str_replace_editor"`

                      Name of the tool.

                      This is how the tool will be called by the model and in `tool_use` blocks.

                    - `allowed_callers: optional array of "direct" or "code_execution_20250825" or "code_execution_20260120" or "code_execution_20260521"`

                      - `"direct"`

                      - `"code_execution_20250825"`

                      - `"code_execution_20260120"`

                      - `"code_execution_20260521"`

                    - `cache_control: optional BetaCacheControlEphemeral or null`

                      Create a cache control breakpoint at this content block.

                    - `defer_loading: optional boolean`

                      If true, tool will not be included in initial system prompt. Only loaded when returned via tool_reference from tool search.

                    - `input_examples: optional array of map[unknown]`

                    - `strict: optional boolean`

                      When true, guarantees schema validation on tool names and inputs

                  - `BetaToolComputerUse20251124 object`

                    - `type: "computer_20251124"`

                    - `display_height_px: number`

                      The height of the display in pixels.

                      minimum: 1

                    - `display_width_px: number`

                      The width of the display in pixels.

                      minimum: 1

                    - `name: "computer"`

                      Name of the tool.

                      This is how the tool will be called by the model and in `tool_use` blocks.

                    - `allowed_callers: optional array of "direct" or "code_execution_20250825" or "code_execution_20260120" or "code_execution_20260521"`

                      - `"direct"`

                      - `"code_execution_20250825"`

                      - `"code_execution_20260120"`

                      - `"code_execution_20260521"`

                    - `cache_control: optional BetaCacheControlEphemeral or null`

                      Create a cache control breakpoint at this content block.

                    - `defer_loading: optional boolean`

                      If true, tool will not be included in initial system prompt. Only loaded when returned via tool_reference from tool search.

                    - `display_number: optional number or null`

                      The X11 display number (e.g. 0, 1) for the display.

                      minimum: 0

                    - `enable_zoom: optional boolean`

                      Whether to enable an action to take a zoomed-in screenshot of the screen.

                    - `input_examples: optional array of map[unknown]`

                    - `strict: optional boolean`

                      When true, guarantees schema validation on tool names and inputs

                  - `BetaComputerToolset20260801 object`

                    The computer toolset: a single `tools[]` entry (carrying no
                    `name`) that declares the computer tool family. The model is
                    served the family's tool with any members disabled via `configs`
                    removed from its schema. Every member is enabled by default, zoom
                    included. The single-tool options `display_number` and
                    `enable_zoom` are not fields of a toolset entry — it carries only
                    `type`, `configs`, and `cache_control`; zoom is controlled
                    via `configs.zoom.enabled`.

                    - `type: "computer_toolset_20260801"`

                    - `cache_control: optional BetaCacheControlEphemeral or null`

                      Create a cache control breakpoint at this content block.

                    - `configs: optional BetaComputerToolsetConfigs or null`

                      Sparse per-member overrides, keyed by member name. Absent, null, and {} are equivalent; a member's defaults apply wherever its key is absent.

                      - `type: optional BetaComputerTypeConfig or null`

                        `type`'s config overrides.

                        - `defer_loading: optional boolean or null`

                          Defer loading for this member. Must resolve to the same value on every enabled member of the toolset.

                        - `enabled: optional boolean or null`

                          Whether this member is offered to the model. Default is per member, per the toolset's documentation. A member whose enabled resolves false is withheld from the served schema.

                      - `cursor_position: optional BetaComputerCursorPositionConfig or null`

                        `cursor_position`'s config overrides.

                        - `defer_loading: optional boolean or null`

                          Defer loading for this member. Must resolve to the same value on every enabled member of the toolset.

                        - `enabled: optional boolean or null`

                          Whether this member is offered to the model. Default is per member, per the toolset's documentation. A member whose enabled resolves false is withheld from the served schema.

                      - `double_click: optional BetaComputerDoubleClickConfig or null`

                        `double_click`'s config overrides.

                        - `defer_loading: optional boolean or null`

                          Defer loading for this member. Must resolve to the same value on every enabled member of the toolset.

                        - `enabled: optional boolean or null`

                          Whether this member is offered to the model. Default is per member, per the toolset's documentation. A member whose enabled resolves false is withheld from the served schema.

                      - `hold_key: optional BetaComputerHoldKeyConfig or null`

                        `hold_key`'s config overrides.

                        - `defer_loading: optional boolean or null`

                          Defer loading for this member. Must resolve to the same value on every enabled member of the toolset.

                        - `enabled: optional boolean or null`

                          Whether this member is offered to the model. Default is per member, per the toolset's documentation. A member whose enabled resolves false is withheld from the served schema.

                      - `key: optional BetaComputerKeyConfig or null`

                        `key`'s config overrides.

                        - `defer_loading: optional boolean or null`

                          Defer loading for this member. Must resolve to the same value on every enabled member of the toolset.

                        - `enabled: optional boolean or null`

                          Whether this member is offered to the model. Default is per member, per the toolset's documentation. A member whose enabled resolves false is withheld from the served schema.

                      - `left_click: optional BetaComputerLeftClickConfig or null`

                        `left_click`'s config overrides.

                        - `defer_loading: optional boolean or null`

                          Defer loading for this member. Must resolve to the same value on every enabled member of the toolset.

                        - `enabled: optional boolean or null`

                          Whether this member is offered to the model. Default is per member, per the toolset's documentation. A member whose enabled resolves false is withheld from the served schema.

                      - `left_click_drag: optional BetaComputerLeftClickDragConfig or null`

                        `left_click_drag`'s config overrides.

                        - `defer_loading: optional boolean or null`

                          Defer loading for this member. Must resolve to the same value on every enabled member of the toolset.

                        - `enabled: optional boolean or null`

                          Whether this member is offered to the model. Default is per member, per the toolset's documentation. A member whose enabled resolves false is withheld from the served schema.

                      - `left_mouse_down: optional BetaComputerLeftMouseDownConfig or null`

                        `left_mouse_down`'s config overrides.

                        - `defer_loading: optional boolean or null`

                          Defer loading for this member. Must resolve to the same value on every enabled member of the toolset.

                        - `enabled: optional boolean or null`

                          Whether this member is offered to the model. Default is per member, per the toolset's documentation. A member whose enabled resolves false is withheld from the served schema.

                      - `left_mouse_up: optional BetaComputerLeftMouseUpConfig or null`

                        `left_mouse_up`'s config overrides.

                        - `defer_loading: optional boolean or null`

                          Defer loading for this member. Must resolve to the same value on every enabled member of the toolset.

                        - `enabled: optional boolean or null`

                          Whether this member is offered to the model. Default is per member, per the toolset's documentation. A member whose enabled resolves false is withheld from the served schema.

                      - `middle_click: optional BetaComputerMiddleClickConfig or null`

                        `middle_click`'s config overrides.

                        - `defer_loading: optional boolean or null`

                          Defer loading for this member. Must resolve to the same value on every enabled member of the toolset.

                        - `enabled: optional boolean or null`

                          Whether this member is offered to the model. Default is per member, per the toolset's documentation. A member whose enabled resolves false is withheld from the served schema.

                      - `mouse_move: optional BetaComputerMouseMoveConfig or null`

                        `mouse_move`'s config overrides.

                        - `defer_loading: optional boolean or null`

                          Defer loading for this member. Must resolve to the same value on every enabled member of the toolset.

                        - `enabled: optional boolean or null`

                          Whether this member is offered to the model. Default is per member, per the toolset's documentation. A member whose enabled resolves false is withheld from the served schema.

                      - `right_click: optional BetaComputerRightClickConfig or null`

                        `right_click`'s config overrides.

                        - `defer_loading: optional boolean or null`

                          Defer loading for this member. Must resolve to the same value on every enabled member of the toolset.

                        - `enabled: optional boolean or null`

                          Whether this member is offered to the model. Default is per member, per the toolset's documentation. A member whose enabled resolves false is withheld from the served schema.

                      - `screenshot: optional BetaComputerScreenshotConfig or null`

                        `screenshot`'s config overrides.

                        - `defer_loading: optional boolean or null`

                          Defer loading for this member. Must resolve to the same value on every enabled member of the toolset.

                        - `enabled: optional boolean or null`

                          Whether this member is offered to the model. Default is per member, per the toolset's documentation. A member whose enabled resolves false is withheld from the served schema.

                      - `scroll: optional BetaComputerScrollConfig or null`

                        `scroll`'s config overrides.

                        - `defer_loading: optional boolean or null`

                          Defer loading for this member. Must resolve to the same value on every enabled member of the toolset.

                        - `enabled: optional boolean or null`

                          Whether this member is offered to the model. Default is per member, per the toolset's documentation. A member whose enabled resolves false is withheld from the served schema.

                      - `triple_click: optional BetaComputerTripleClickConfig or null`

                        `triple_click`'s config overrides.

                        - `defer_loading: optional boolean or null`

                          Defer loading for this member. Must resolve to the same value on every enabled member of the toolset.

                        - `enabled: optional boolean or null`

                          Whether this member is offered to the model. Default is per member, per the toolset's documentation. A member whose enabled resolves false is withheld from the served schema.

                      - `wait: optional BetaComputerWaitConfig or null`

                        `wait`'s config overrides.

                        - `defer_loading: optional boolean or null`

                          Defer loading for this member. Must resolve to the same value on every enabled member of the toolset.

                        - `enabled: optional boolean or null`

                          Whether this member is offered to the model. Default is per member, per the toolset's documentation. A member whose enabled resolves false is withheld from the served schema.

                      - `zoom: optional BetaComputerZoomConfig or null`

                        `zoom`'s config overrides.

                        - `defer_loading: optional boolean or null`

                          Defer loading for this member. Must resolve to the same value on every enabled member of the toolset.

                        - `enabled: optional boolean or null`

                          Whether this member is offered to the model. Default is per member, per the toolset's documentation. A member whose enabled resolves false is withheld from the served schema.

                  - `BetaToolTextEditor20250124 object`

                    - `type: "text_editor_20250124"`

                    - `name: "str_replace_editor"`

                      Name of the tool.

                      This is how the tool will be called by the model and in `tool_use` blocks.

                    - `allowed_callers: optional array of "direct" or "code_execution_20250825" or "code_execution_20260120" or "code_execution_20260521"`

                      - `"direct"`

                      - `"code_execution_20250825"`

                      - `"code_execution_20260120"`

                      - `"code_execution_20260521"`

                    - `cache_control: optional BetaCacheControlEphemeral or null`

                      Create a cache control breakpoint at this content block.

                    - `defer_loading: optional boolean`

                      If true, tool will not be included in initial system prompt. Only loaded when returned via tool_reference from tool search.

                    - `input_examples: optional array of map[unknown]`

                    - `strict: optional boolean`

                      When true, guarantees schema validation on tool names and inputs

                  - `BetaToolTextEditor20250429 object`

                    - `type: "text_editor_20250429"`

                    - `name: "str_replace_based_edit_tool"`

                      Name of the tool.

                      This is how the tool will be called by the model and in `tool_use` blocks.

                    - `allowed_callers: optional array of "direct" or "code_execution_20250825" or "code_execution_20260120" or "code_execution_20260521"`

                      - `"direct"`

                      - `"code_execution_20250825"`

                      - `"code_execution_20260120"`

                      - `"code_execution_20260521"`

                    - `cache_control: optional BetaCacheControlEphemeral or null`

                      Create a cache control breakpoint at this content block.

                    - `defer_loading: optional boolean`

                      If true, tool will not be included in initial system prompt. Only loaded when returned via tool_reference from tool search.

                    - `input_examples: optional array of map[unknown]`

                    - `strict: optional boolean`

                      When true, guarantees schema validation on tool names and inputs

                  - `BetaToolTextEditor20250728 object`

                    - `type: "text_editor_20250728"`

                    - `name: "str_replace_based_edit_tool"`

                      Name of the tool.

                      This is how the tool will be called by the model and in `tool_use` blocks.

                    - `allowed_callers: optional array of "direct" or "code_execution_20250825" or "code_execution_20260120" or "code_execution_20260521"`

                      - `"direct"`

                      - `"code_execution_20250825"`

                      - `"code_execution_20260120"`

                      - `"code_execution_20260521"`

                    - `cache_control: optional BetaCacheControlEphemeral or null`

                      Create a cache control breakpoint at this content block.

                    - `defer_loading: optional boolean`

                      If true, tool will not be included in initial system prompt. Only loaded when returned via tool_reference from tool search.

                    - `input_examples: optional array of map[unknown]`

                    - `max_characters: optional number or null`

                      Maximum number of characters to display when viewing a file. If not specified, defaults to displaying the full file.

                      minimum: 1

                    - `strict: optional boolean`

                      When true, guarantees schema validation on tool names and inputs

                  - `BetaWebSearchTool20250305 object`

                    - `type: "web_search_20250305"`

                    - `name: "web_search"`

                      Name of the tool.

                      This is how the tool will be called by the model and in `tool_use` blocks.

                    - `allowed_callers: optional array of "direct" or "code_execution_20250825" or "code_execution_20260120" or "code_execution_20260521"`

                      - `"direct"`

                      - `"code_execution_20250825"`

                      - `"code_execution_20260120"`

                      - `"code_execution_20260521"`

                    - `allowed_domains: optional array of string or null`

                      If provided, only these domains will be included in results. Cannot be used alongside `blocked_domains`.

                    - `blocked_domains: optional array of string or null`

                      If provided, these domains will never appear in results. Cannot be used alongside `allowed_domains`.

                    - `cache_control: optional BetaCacheControlEphemeral or null`

                      Create a cache control breakpoint at this content block.

                    - `defer_loading: optional boolean`

                      If true, tool will not be included in initial system prompt. Only loaded when returned via tool_reference from tool search.

                    - `max_uses: optional number or null`

                      Maximum number of times the tool can be used in the API request.

                      minimum: 1

                    - `strict: optional boolean`

                      When true, guarantees schema validation on tool names and inputs

                    - `user_location: optional BetaUserLocation or null`

                      Parameters for the user's location. Used to provide more relevant search results.

                      - `type: "approximate"`

                      - `city: optional string or null`

                        The city of the user.

                        minLength: 1, maxLength: 255

                      - `country: optional string or null`

                        The two letter [ISO country code](https://en.wikipedia.org/wiki/ISO_3166-1_alpha-2) of the user.

                        minLength: 2, maxLength: 2

                      - `region: optional string or null`

                        The region of the user.

                        minLength: 1, maxLength: 255

                      - `timezone: optional string or null`

                        The [IANA timezone](https://nodatime.org/TimeZones) of the user.

                        minLength: 1, maxLength: 255

                  - `BetaWebFetchTool20250910 object`

                    - `type: "web_fetch_20250910"`

                    - `name: "web_fetch"`

                      Name of the tool.

                      This is how the tool will be called by the model and in `tool_use` blocks.

                    - `allowed_callers: optional array of "direct" or "code_execution_20250825" or "code_execution_20260120" or "code_execution_20260521"`

                      - `"direct"`

                      - `"code_execution_20250825"`

                      - `"code_execution_20260120"`

                      - `"code_execution_20260521"`

                    - `allowed_domains: optional array of string or null`

                      List of domains to allow fetching from

                    - `blocked_domains: optional array of string or null`

                      List of domains to block fetching from

                    - `cache_control: optional BetaCacheControlEphemeral or null`

                      Create a cache control breakpoint at this content block.

                    - `citations: optional BetaCitationsConfigParam or null`

                      Citations configuration for fetched documents. Citations are disabled by default.

                      - `enabled: optional boolean`

                    - `defer_loading: optional boolean`

                      If true, tool will not be included in initial system prompt. Only loaded when returned via tool_reference from tool search.

                    - `max_content_tokens: optional number or null`

                      Maximum number of tokens used by including web page text content in the context. The limit is approximate and does not apply to binary content such as PDFs.

                      minimum: 1

                    - `max_uses: optional number or null`

                      Maximum number of times the tool can be used in the API request.

                      minimum: 1

                    - `strict: optional boolean`

                      When true, guarantees schema validation on tool names and inputs

                    - `url_sources: optional BetaWebFetchURLSources or null`

                      Which sources contribute to the set of URLs the tool may fetch. Omitted means every source.

                      - `client_tool_results: optional BetaWebFetchURLSourceAll or BetaWebFetchURLSourceNone or BetaWebFetchURLSourceOnly or BetaWebFetchURLSourceExcept`

                        Which client tools' results contribute fetchable URLs: "all", "none", or an only or except list of client tool names from tools[].

                        - `BetaWebFetchURLSourceAll object`

                          The `url_sources` variant under which a source contributes in
                          full: every result of the tool filter's source, or all user input.

                          - `type: "all"`

                        - `BetaWebFetchURLSourceNone object`

                          The `url_sources` variant under which a source contributes nothing:
                          no result of the tool filter's source, or no user input.

                          - `type: "none"`

                        - `BetaWebFetchURLSourceOnly object`

                          The tool filter variant under which only the named tools' results
                          contribute.

                          - `type: "only"`

                          - `tools: array of BetaWebFetchURLSourceToolReference`

                            - `type: "tool_reference"`

                            - `name: string`

                        - `BetaWebFetchURLSourceExcept object`

                          The tool filter variant under which every result but the named
                          tools' contributes.

                          - `type: "except"`

                          - `tools: array of BetaWebFetchURLSourceToolReference`

                            - `type: "tool_reference"`

                            - `name: string`

                      - `server_tool_results: optional BetaWebFetchURLSourceAll or BetaWebFetchURLSourceNone or BetaWebFetchURLSourceOnly or BetaWebFetchURLSourceExcept`

                        Which server tools' results contribute fetchable URLs: "all", "none", or an only or except list of server tool names from tools[]; only web_search and web_fetch results ever contribute.

                        - `BetaWebFetchURLSourceAll object`

                          The `url_sources` variant under which a source contributes in
                          full: every result of the tool filter's source, or all user input.

                        - `BetaWebFetchURLSourceNone object`

                          The `url_sources` variant under which a source contributes nothing:
                          no result of the tool filter's source, or no user input.

                        - `BetaWebFetchURLSourceOnly object`

                          The tool filter variant under which only the named tools' results
                          contribute.

                        - `BetaWebFetchURLSourceExcept object`

                          The tool filter variant under which every result but the named
                          tools' contributes.

                      - `user_input: optional BetaWebFetchURLSourceAll or BetaWebFetchURLSourceNone`

                        Whether URLs in user messages are fetchable: "all" or "none".

                        - `BetaWebFetchURLSourceAll object`

                          The `url_sources` variant under which a source contributes in
                          full: every result of the tool filter's source, or all user input.

                        - `BetaWebFetchURLSourceNone object`

                          The `url_sources` variant under which a source contributes nothing:
                          no result of the tool filter's source, or no user input.

                  - `BetaWebSearchTool20260209 object`

                    - `type: "web_search_20260209"`

                    - `name: "web_search"`

                      Name of the tool.

                      This is how the tool will be called by the model and in `tool_use` blocks.

                    - `allowed_callers: optional array of "direct" or "code_execution_20250825" or "code_execution_20260120" or "code_execution_20260521"`

                      - `"direct"`

                      - `"code_execution_20250825"`

                      - `"code_execution_20260120"`

                      - `"code_execution_20260521"`

                    - `allowed_domains: optional array of string or null`

                      If provided, only these domains will be included in results. Cannot be used alongside `blocked_domains`.

                    - `blocked_domains: optional array of string or null`

                      If provided, these domains will never appear in results. Cannot be used alongside `allowed_domains`.

                    - `cache_control: optional BetaCacheControlEphemeral or null`

                      Create a cache control breakpoint at this content block.

                    - `defer_loading: optional boolean`

                      If true, tool will not be included in initial system prompt. Only loaded when returned via tool_reference from tool search.

                    - `max_uses: optional number or null`

                      Maximum number of times the tool can be used in the API request.

                      minimum: 1

                    - `strict: optional boolean`

                      When true, guarantees schema validation on tool names and inputs

                    - `user_location: optional BetaUserLocation or null`

                      Parameters for the user's location. Used to provide more relevant search results.

                  - `BetaWebFetchTool20260209 object`

                    - `type: "web_fetch_20260209"`

                    - `name: "web_fetch"`

                      Name of the tool.

                      This is how the tool will be called by the model and in `tool_use` blocks.

                    - `allowed_callers: optional array of "direct" or "code_execution_20250825" or "code_execution_20260120" or "code_execution_20260521"`

                      - `"direct"`

                      - `"code_execution_20250825"`

                      - `"code_execution_20260120"`

                      - `"code_execution_20260521"`

                    - `allowed_domains: optional array of string or null`

                      List of domains to allow fetching from

                    - `blocked_domains: optional array of string or null`

                      List of domains to block fetching from

                    - `cache_control: optional BetaCacheControlEphemeral or null`

                      Create a cache control breakpoint at this content block.

                    - `citations: optional BetaCitationsConfigParam or null`

                      Citations configuration for fetched documents. Citations are disabled by default.

                    - `defer_loading: optional boolean`

                      If true, tool will not be included in initial system prompt. Only loaded when returned via tool_reference from tool search.

                    - `max_content_tokens: optional number or null`

                      Maximum number of tokens used by including web page text content in the context. The limit is approximate and does not apply to binary content such as PDFs.

                      minimum: 1

                    - `max_uses: optional number or null`

                      Maximum number of times the tool can be used in the API request.

                      minimum: 1

                    - `strict: optional boolean`

                      When true, guarantees schema validation on tool names and inputs

                    - `url_sources: optional BetaWebFetchURLSources or null`

                      Which sources contribute to the set of URLs the tool may fetch. Omitted means every source.

                  - `BetaWebFetchTool20260309 object`

                    Web fetch tool with use_cache parameter for bypassing cached content.

                    - `type: "web_fetch_20260309"`

                    - `name: "web_fetch"`

                      Name of the tool.

                      This is how the tool will be called by the model and in `tool_use` blocks.

                    - `allowed_callers: optional array of "direct" or "code_execution_20250825" or "code_execution_20260120" or "code_execution_20260521"`

                      - `"direct"`

                      - `"code_execution_20250825"`

                      - `"code_execution_20260120"`

                      - `"code_execution_20260521"`

                    - `allowed_domains: optional array of string or null`

                      List of domains to allow fetching from

                    - `blocked_domains: optional array of string or null`

                      List of domains to block fetching from

                    - `cache_control: optional BetaCacheControlEphemeral or null`

                      Create a cache control breakpoint at this content block.

                    - `citations: optional BetaCitationsConfigParam or null`

                      Citations configuration for fetched documents. Citations are disabled by default.

                    - `defer_loading: optional boolean`

                      If true, tool will not be included in initial system prompt. Only loaded when returned via tool_reference from tool search.

                    - `max_content_tokens: optional number or null`

                      Maximum number of tokens used by including web page text content in the context. The limit is approximate and does not apply to binary content such as PDFs.

                      minimum: 1

                    - `max_uses: optional number or null`

                      Maximum number of times the tool can be used in the API request.

                      minimum: 1

                    - `strict: optional boolean`

                      When true, guarantees schema validation on tool names and inputs

                    - `url_sources: optional BetaWebFetchURLSources or null`

                      Which sources contribute to the set of URLs the tool may fetch. Omitted means every source.

                    - `use_cache: optional boolean`

                      Whether to use cached content. Set to false to bypass the cache and fetch fresh content. Only set to false when the user explicitly requests fresh content or when fetching rapidly-changing sources.

                  - `BetaWebSearchTool20260318 object`

                    - `type: "web_search_20260318"`

                    - `name: "web_search"`

                      Name of the tool.

                      This is how the tool will be called by the model and in `tool_use` blocks.

                    - `allowed_callers: optional array of "direct" or "code_execution_20250825" or "code_execution_20260120" or "code_execution_20260521"`

                      - `"direct"`

                      - `"code_execution_20250825"`

                      - `"code_execution_20260120"`

                      - `"code_execution_20260521"`

                    - `allowed_domains: optional array of string or null`

                      If provided, only these domains will be included in results. Cannot be used alongside `blocked_domains`.

                    - `blocked_domains: optional array of string or null`

                      If provided, these domains will never appear in results. Cannot be used alongside `allowed_domains`.

                    - `cache_control: optional BetaCacheControlEphemeral or null`

                      Create a cache control breakpoint at this content block.

                    - `defer_loading: optional boolean`

                      If true, tool will not be included in initial system prompt. Only loaded when returned via tool_reference from tool search.

                    - `max_uses: optional number or null`

                      Maximum number of times the tool can be used in the API request.

                      minimum: 1

                    - `response_inclusion: optional "full" or "excluded"`

                      How this tool's result blocks appear in the API response when the result was consumed by a completed code_execution call in the same turn. 'full' returns the complete content (default). 'excluded' drops the nested server_tool_use and result block pair entirely. Results from direct calls, or from code_execution calls that paused before completing, are always returned in full so they can be sent back on the next turn.

                      - `"full"`

                      - `"excluded"`

                    - `strict: optional boolean`

                      When true, guarantees schema validation on tool names and inputs

                    - `user_location: optional BetaUserLocation or null`

                      Parameters for the user's location. Used to provide more relevant search results.

                  - `BetaWebFetchTool20260318 object`

                    - `type: "web_fetch_20260318"`

                    - `name: "web_fetch"`

                      Name of the tool.

                      This is how the tool will be called by the model and in `tool_use` blocks.

                    - `allowed_callers: optional array of "direct" or "code_execution_20250825" or "code_execution_20260120" or "code_execution_20260521"`

                      - `"direct"`

                      - `"code_execution_20250825"`

                      - `"code_execution_20260120"`

                      - `"code_execution_20260521"`

                    - `allowed_domains: optional array of string or null`

                      List of domains to allow fetching from

                    - `blocked_domains: optional array of string or null`

                      List of domains to block fetching from

                    - `cache_control: optional BetaCacheControlEphemeral or null`

                      Create a cache control breakpoint at this content block.

                    - `citations: optional BetaCitationsConfigParam or null`

                      Citations configuration for fetched documents. Citations are disabled by default.

                    - `defer_loading: optional boolean`

                      If true, tool will not be included in initial system prompt. Only loaded when returned via tool_reference from tool search.

                    - `max_content_tokens: optional number or null`

                      Maximum number of tokens used by including web page text content in the context. The limit is approximate and does not apply to binary content such as PDFs.

                      minimum: 1

                    - `max_uses: optional number or null`

                      Maximum number of times the tool can be used in the API request.

                      minimum: 1

                    - `response_inclusion: optional "full" or "excluded"`

                      How this tool's result blocks appear in the API response when the result was consumed by a completed code_execution call in the same turn. 'full' returns the complete content (default). 'excluded' drops the nested server_tool_use and result block pair entirely. Results from direct calls, or from code_execution calls that paused before completing, are always returned in full so they can be sent back on the next turn.

                      - `"full"`

                      - `"excluded"`

                    - `strict: optional boolean`

                      When true, guarantees schema validation on tool names and inputs

                    - `url_sources: optional BetaWebFetchURLSources or null`

                      Which sources contribute to the set of URLs the tool may fetch. Omitted means every source.

                    - `use_cache: optional boolean`

                      Whether to use cached content. Set to false to bypass the cache and fetch fresh content. Only set to false when the user explicitly requests fresh content or when fetching rapidly-changing sources.

                  - `BetaAdvisorTool20260301 object`

                    - `type: "advisor_20260301"`

                    - `model: Model`

                      The model that will complete your prompt.

                      See [models](https://docs.anthropic.com/en/docs/models-overview) for additional details and options.

                      - `"claude-opus-5-6"`

                        Powerful intelligence for coding, knowledge work, and long-running agents

                      - `"claude-sonnet-5-6"`

                        Efficient model for coding and agents

                      - `"claude-fable-5-2"`

                        Built for the most ambitious work in coding, enterprise workflows, and the sciences

                      - `"claude-mythos-5-2"`

                        Built for the most demanding cybersecurity and life sciences research, available through verification programs

                      - `"claude-haiku-5-5"`

                        Fastest model for high-volume, real-time tasks

                      - `"claude-sonnet-5-5"`

                        Efficient model for coding and agents

                      - `"claude-fable-5-1"`

                        Frontier intelligence for ambitious tasks across coding, scientific discovery, and enterprise workflows

                      - `"claude-opus-5-5"`

                        Powerful intelligence for coding, knowledge work, and long-running agents

                      - `"claude-mythos-5-1"`

                        Our most capable model for cybersecurity and biology research, available through trusted access programs

                      - `"claude-sonnet-5"`

                        Efficient model for coding and agents

                      - `"claude-fable-5"`

                        Next generation of intelligence for the hardest knowledge work and coding problems

                      - `"claude-mythos-5"`

                        Most capable model for cybersecurity and biology research

                      - `"claude-opus-5"`

                        Powerful intelligence for long-running agents and coding

                      - `"claude-opus-4-8"`

                        Powerful intelligence for long-running agents and coding

                      - `"claude-opus-4-7"`

                        Powerful intelligence for long-running agents and coding

                      - `"claude-opus-4-6"`

                        Powerful intelligence for long-running agents and coding

                      - `"claude-sonnet-4-6"`

                        Best combination of speed and intelligence

                      - `"claude-haiku-4-5"`

                      - `"claude-haiku-4-5-20251001"`

                      - `"claude-opus-4-5"`

                        **Deprecated**: Will reach end-of-life on January 22, 2027. Please migrate to claude-opus-5-5. Visit https://docs.anthropic.com/en/docs/resources/model-deprecations for more information.

                        Powerful intelligence for long-running agents and coding

                      - `"claude-opus-4-5-20251101"`

                        **Deprecated**: Will reach end-of-life on January 22, 2027. Please migrate to claude-opus-5-5. Visit https://docs.anthropic.com/en/docs/resources/model-deprecations for more information.

                        Powerful intelligence for long-running agents and coding

                      - `string`

                    - `name: "advisor"`

                      Name of the tool.

                      This is how the tool will be called by the model and in `tool_use` blocks.

                    - `allowed_callers: optional array of "direct" or "code_execution_20250825" or "code_execution_20260120" or "code_execution_20260521"`

                      - `"direct"`

                      - `"code_execution_20250825"`

                      - `"code_execution_20260120"`

                      - `"code_execution_20260521"`

                    - `cache_control: optional BetaCacheControlEphemeral or null`

                      Create a cache control breakpoint at this content block.

                    - `caching: optional BetaCacheControlEphemeral or null`

                      Caching for the advisor's own prompt. When set, each advisor call writes a cache entry at the given TTL so subsequent calls in the same conversation read the stable prefix. When omitted, the advisor prompt is not cached.

                    - `defer_loading: optional boolean`

                      If true, tool will not be included in initial system prompt. Only loaded when returned via tool_reference from tool search.

                    - `max_tokens: optional number or null`

                      Bounds the advisor's total output (thinking + text) per call. When the advisor hits this cap, the returned advisor_result or advisor_redacted_result block carries stop_reason='max_tokens', and a truncation note is appended to the advice text the worker model sees (inside the encrypted blob in redacted mode). When set, the API also passes the advisor its remaining-token budget, so the advisor shapes its output toward the cap. When omitted, the advisor model's default output cap applies and the API doesn't pass a budget.

                      minimum: 1024

                    - `max_uses: optional number or null`

                      Maximum number of times the tool can be used in the API request.

                      minimum: 1

                    - `strict: optional boolean`

                      When true, guarantees schema validation on tool names and inputs

                  - `BetaToolSearchToolBM25_20251119 object`

                    - `type: "tool_search_tool_bm25_20251119" or "tool_search_tool_bm25"`

                      - `"tool_search_tool_bm25_20251119"`

                      - `"tool_search_tool_bm25"`

                    - `name: "tool_search_tool_bm25"`

                      Name of the tool.

                      This is how the tool will be called by the model and in `tool_use` blocks.

                    - `allowed_callers: optional array of "direct" or "code_execution_20250825" or "code_execution_20260120" or "code_execution_20260521"`

                      - `"direct"`

                      - `"code_execution_20250825"`

                      - `"code_execution_20260120"`

                      - `"code_execution_20260521"`

                    - `cache_control: optional BetaCacheControlEphemeral or null`

                      Create a cache control breakpoint at this content block.

                    - `defer_loading: optional boolean`

                      If true, tool will not be included in initial system prompt. Only loaded when returned via tool_reference from tool search.

                    - `strict: optional boolean`

                      When true, guarantees schema validation on tool names and inputs

                  - `BetaToolSearchToolRegex20251119 object`

                    - `type: "tool_search_tool_regex_20251119" or "tool_search_tool_regex"`

                      - `"tool_search_tool_regex_20251119"`

                      - `"tool_search_tool_regex"`

                    - `name: "tool_search_tool_regex"`

                      Name of the tool.

                      This is how the tool will be called by the model and in `tool_use` blocks.

                    - `allowed_callers: optional array of "direct" or "code_execution_20250825" or "code_execution_20260120" or "code_execution_20260521"`

                      - `"direct"`

                      - `"code_execution_20250825"`

                      - `"code_execution_20260120"`

                      - `"code_execution_20260521"`

                    - `cache_control: optional BetaCacheControlEphemeral or null`

                      Create a cache control breakpoint at this content block.

                    - `defer_loading: optional boolean`

                      If true, tool will not be included in initial system prompt. Only loaded when returned via tool_reference from tool search.

                    - `strict: optional boolean`

                      When true, guarantees schema validation on tool names and inputs

                  - `BetaMCPToolset object`

                    Configuration for a group of tools from an MCP server.

                    Allows configuring enabled status and defer_loading for all tools
                    from an MCP server, with optional per-tool overrides.

                    - `type: "mcp_toolset"`

                    - `mcp_server_name: string`

                      Name of the MCP server to configure tools for

                      minLength: 1, maxLength: 255

                    - `cache_control: optional BetaCacheControlEphemeral or null`

                      Create a cache control breakpoint at this content block.

                    - `configs: optional map[BetaMCPToolConfig] or null`

                      Configuration overrides for specific tools, keyed by tool name

                      - `defer_loading: optional boolean`

                      - `enabled: optional boolean`

                    - `default_config: optional BetaMCPToolDefaultConfig`

                      Default configuration applied to all tools from this server

                      - `defer_loading: optional boolean`

                      - `enabled: optional boolean`

                    - `tools: optional array of BetaMCPToolParam or null`

                      The server's tool listing, pinned: when present, the server is not asked for its tools before sampling and exactly these entries, with `default_config` and `configs` applied, are the toolset's tools. Copy it from the `mcp_tool_listing` block of an earlier response.

                      - `input_schema: map[unknown]`

                        The tool's input schema as the MCP server lists it, verbatim.

                      - `name: string`

                        The tool's name as the MCP server lists it (not prefixed with the server name).

                        minLength: 1

                      - `description: optional string or null`

                        The tool's description as the MCP server lists it.

                  - `BetaWaitTool20261101 object`

                    The tool that the model calls when it has nothing to do until a running
                    tool call has a result.

                    Declare it from the first request of a conversation, so that `tools` does not
                    change midway. A request must declare it once `messages` holds a `tool_result`
                    whose `status` is `running`, or a later result for the same call.

                    The API does not wait. After a `wait` call, send your next request when a
                    result is ready, or when any `timeout_seconds` in the `wait` call's input or
                    your `max_wait_seconds` has passed. In that request, answer the `wait` call
                    with a `tool_result` of its own, and send each ready result as a `tool_result`
                    with the `tool_use_id` of the call that it belongs to.

                    - `type: "wait_20261101"`

                    - `name: "wait"`

                      Name of the tool.

                      This is how the tool will be called by the model and in `tool_use` blocks.

                    - `cache_control: optional BetaCacheControlEphemeral or null`

                      Create a cache control breakpoint at this content block.

                    - `max_wait_seconds: optional number`

                      The longest that one wait may last, in seconds. The model is told this limit. The API does not enforce it, so your code must end the wait.

                      minimum: 1, maximum: 86400

          - `BetaResponseToolRemovalBlock object`

            An entry of a `compaction` block's `tool_changes`: a tool of the
            request's `tools` (or an MCP tool or toolset) that the compacted range
            withdrew. Send it back unchanged.

            - `type: "tool_removal"`

              default: tool_removal

            - `tool: BetaResponseToolChangeToolReference or BetaResponseToolChangeMCPToolReference or BetaResponseToolChangeMCPToolsetReference`

              A reference to the withdrawn `tools` entry, MCP tool or MCP toolset.

              - `BetaResponseToolChangeToolReference object`

                Reference to a single tool, by the name the model uses to call it, as
                a `compaction` block's `tool_changes` entry reports it: a tool
                declared in `tools` or defined by an earlier `tool_addition` block.
                Send it back unchanged with the block.

              - `BetaResponseToolChangeMCPToolReference object`

                Reference to a single MCP tool, by its server and its name on that
                server, as a `compaction` block's `tool_changes` entry reports it.
                Send it back unchanged with the block.

              - `BetaResponseToolChangeMCPToolsetReference object`

                Reference to every tool in the named MCP server's toolset, as a
                `compaction` block's `tool_changes` entry reports it. Send it back
                unchanged with the block.

      - `BetaFallbackBlock object`

        Marks the point in `content` where one model's output gives way to the next.

        One block appears per hop where a preceding model actually ran this turn and
        declined. A turn where no preceding model ran and declined has no such
        boundary and carries no block — the signal for whether a fallback model
        served the response is the presence of a `fallback_message` entry in
        `usage.iterations`, not this block.

        The block is treated like a server-tool content block for streaming: it
        arrives via the standard `content_block_start` / `content_block_stop`
        pair and carries no deltas.

        - `type: "fallback"`

          default: fallback

        - `from: BetaFallbackInfo`

          The model whose output ends at this point — the model that declined at this hop. When the declining hop is the requested model, its `model` echoes the top-level `model` string the caller sent (alias or canonical); when the declining hop is a fallback model, its `model` is that model's canonical id.

          - `model: Model`

            The model that will complete your prompt.

            See [models](https://docs.anthropic.com/en/docs/models-overview) for additional details and options.

        - `to: BetaFallbackInfo`

          The fallback model producing the content that follows this block. Its `model` is always the canonical id.

        - `trigger: BetaFallbackRefusalTrigger`

          What caused the `from` model to hand over at this hop.

          - `type: "refusal"`

            default: refusal

          - `category: "cyber" or "bio" or "frontier_llm" or 3 more or null`

            The policy category that triggered the `from` model's refusal at this hop. `null` when the refusal doesn't map to a named category. Same vocabulary as `stop_details.category`.

            - `"cyber"`

              The request could enable cyber harm, such as malware or exploit development. Benign cybersecurity work can also trigger this category.

            - `"bio"`

              The request could enable biological harm, such as dangerous lab methods. Beneficial life sciences work can also trigger this category.

            - `"frontier_llm"`

              The request may involve work that could speed up frontier AI development. Adjacent AI research work can also trigger this category.

            - `"reasoning_extraction"`

              The request asks the model to reproduce its internal reasoning in the response text. To get reasoning in a structured form instead, use [adaptive thinking](https://platform.claude.com/docs/en/build-with-claude/adaptive-thinking?sdk=http).

            - `"general_harms"`

              The request could be related to an area that was determined as harmful. Benign work might sometimes trigger this category.

            - `"cryptanalysis"`

              The request could help with research aimed at breaking widely used cryptography deployed in real-world systems, including legacy or deprecated schemes, or at solving the math problems that this cryptography relies on. Benign math and cybersecurity work can also trigger this category.

      - `BetaMCPToolListingBlock object`

        The tool listing the server fetched from an MCP server while producing
        this response. Send the assistant message back unchanged, this block
        included, so later requests use this listing instead of asking the MCP
        server again.

        - `type: "mcp_tool_listing"`

          default: mcp_tool_listing

        - `mcp_server_name: string`

        - `tools: array of BetaMCPTool`

          - `input_schema: map[unknown]`

          - `name: string`

          - `description: optional string`

    - `context_management: BetaContextManagementResponse or null`

      Context management response.

      Information about context management strategies applied during the request.

      - `applied_edits: array of BetaClearToolUses20250919EditResponse or BetaClearThinking20251015EditResponse`

        List of context management edits that were applied.

        - `BetaClearToolUses20250919EditResponse object`

          - `type: "clear_tool_uses_20250919"`

            The type of context management edit applied.

            default: clear_tool_uses_20250919

          - `cleared_input_tokens: number`

            Number of input tokens cleared by this edit.

            minimum: 0

          - `cleared_tool_uses: number`

            Number of tool uses that were cleared.

            minimum: 0

        - `BetaClearThinking20251015EditResponse object`

          - `type: "clear_thinking_20251015"`

            The type of context management edit applied.

            default: clear_thinking_20251015

          - `cleared_input_tokens: number`

            Number of input tokens cleared by this edit.

            minimum: 0

          - `cleared_thinking_turns: number`

            Number of thinking turns that were cleared.

            minimum: 0

    - `diagnostics: BetaDiagnostics or null`

      Request-level diagnostics. `null` when the request did not supply `diagnostics`, or when it did and no prompt-cache divergence was detected.

      - `cache_miss_reason: BetaCacheMissReason or null`

        Explains why the prompt cache could not fully reuse the prefix from the request identified by `diagnostics.previous_message_id`. `null` means diagnosis is still pending — the response was serialized before the background comparison completed.

        - `BetaCacheMissModelChanged object`

          A `cache_miss_reason` for a request whose `model` or `speed` differs from the previous request's.

          See the [cache diagnostics guide](https://platform.claude.com/docs/en/build-with-claude/cache-diagnostics?sdk=http#cache-miss-reason-types) to learn what to change for each reason.

          - `type: "model_changed"`

            default: model_changed

          - `cache_missed_input_tokens: number`

            Approximate number of input tokens that would have been read from cache had the prefix matched the previous request.

        - `BetaCacheMissSystemChanged object`

          A `cache_miss_reason` for a request whose `system` differs from the previous request's.

          See the [cache diagnostics guide](https://platform.claude.com/docs/en/build-with-claude/cache-diagnostics?sdk=http#cache-miss-reason-types) to learn what to change for each reason.

          - `type: "system_changed"`

            default: system_changed

          - `cache_missed_input_tokens: number`

            Approximate number of input tokens that would have been read from cache had the prefix matched the previous request.

        - `BetaCacheMissToolsChanged object`

          A `cache_miss_reason` for a request whose `tools` differ from the previous request's, for example because tools were added, removed, or reordered.

          See the [cache diagnostics guide](https://platform.claude.com/docs/en/build-with-claude/cache-diagnostics?sdk=http#cache-miss-reason-types) to learn what to change for each reason.

          - `type: "tools_changed"`

            default: tools_changed

          - `cache_missed_input_tokens: number`

            Approximate number of input tokens that would have been read from cache had the prefix matched the previous request.

        - `BetaCacheMissMessagesChanged object`

          A `cache_miss_reason` for a request whose `messages` differ from the previous request's in an earlier entry, instead of only having entries appended. The `model`, `system`, and `tools` match.

          See the [cache diagnostics guide](https://platform.claude.com/docs/en/build-with-claude/cache-diagnostics?sdk=http#cache-miss-reason-types) to learn what to change for each reason.

          - `type: "messages_changed"`

            default: messages_changed

          - `cache_missed_input_tokens: number`

            Approximate number of input tokens that would have been read from cache had the prefix matched the previous request.

        - `BetaCacheMissPreviousMessageNotFound object`

          A `cache_miss_reason` for when the API doesn't have a stored record of the request that `diagnostics.previous_message_id` references.

          This doesn't mean that this request changed.

          See the [cache diagnostics guide](https://platform.claude.com/docs/en/build-with-claude/cache-diagnostics?sdk=http#cache-miss-reason-types) to learn what to change for each reason.

          - `type: "previous_message_not_found"`

            default: previous_message_not_found

        - `BetaCacheMissUnavailable object`

          A `cache_miss_reason` for when the API can't give a diagnosis. The request itself was processed normally.

          This includes a request whose `model`, `system`, and `tools` match the previous request's but whose other prompt-affecting parameters, such as `thinking` or `tool_choice`, differ.

          See the [cache diagnostics guide](https://platform.claude.com/docs/en/build-with-claude/cache-diagnostics?sdk=http#cache-miss-reason-types) to learn what to change for each reason.

          - `type: "unavailable"`

            default: unavailable

    - `model: Model`

      The model that will complete your prompt.

      See [models](https://docs.anthropic.com/en/docs/models-overview) for additional details and options.

    - `role: "assistant"`

      Conversational role of the generated message.

      This will always be `"assistant"`.

      default: assistant

    - `stop_details: BetaStopDetails or null`

      Structured information about why model output stopped.

      This is `null` when the `stop_reason` has no additional detail to report.

      - `BetaRefusalStopDetails object`

        Structured information about a refusal.

        - `type: "refusal"`

          default: refusal

        - `category: "cyber" or "bio" or "frontier_llm" or 3 more or null`

          The policy category that triggered the refusal.

          `null` when the refusal doesn't map to a named category.

          - `"cyber"`

            The request could enable cyber harm, such as malware or exploit development. Benign cybersecurity work can also trigger this category.

          - `"bio"`

            The request could enable biological harm, such as dangerous lab methods. Beneficial life sciences work can also trigger this category.

          - `"frontier_llm"`

            The request may involve work that could speed up frontier AI development. Adjacent AI research work can also trigger this category.

          - `"reasoning_extraction"`

            The request asks the model to reproduce its internal reasoning in the response text. To get reasoning in a structured form instead, use [adaptive thinking](https://platform.claude.com/docs/en/build-with-claude/adaptive-thinking?sdk=http).

          - `"general_harms"`

            The request could be related to an area that was determined as harmful. Benign work might sometimes trigger this category.

          - `"cryptanalysis"`

            The request could help with research aimed at breaking widely used cryptography deployed in real-world systems, including legacy or deprecated schemes, or at solving the math problems that this cryptography relies on. Benign math and cybersecurity work can also trigger this category.

        - `explanation: string or null`

          Human-readable explanation of the refusal.

          This text is not guaranteed to be stable. `null` when no explanation is available for the category.

        - `fallback_credit_token: string or null`

          Opaque code that refunds the cache-miss cost when retrying this refused
          request on the fallback model. Pass it as `fallback_credit_token` on the
          retry request. Expires 5 minutes after the refusal.

          The retry is sent either with the same request body (`system`, `messages`,
          `tools`, and other render-shaping fields), or with the same body plus one
          appended `assistant` message whose content is the partial text (with any
          trailing whitespace stripped from the final text block) and paired
          server-tool blocks from this refusal — which also authorizes that
          appended turn as an assistant-prefill continuation on models that otherwise
          disallow prefill. A token minted mid-server-tool-loop whose partial content
          was continuable may only be redeemed the second way — if a same-body retry
          is rejected with a 400 saying the token must be redeemed by continuing the
          partial response, retry the second way instead. Either way: same workspace,
          same platform; a mismatch is a 400. Resending a token for an already-warm
          prefix is permitted but yields no additional credit.

          `null` when the refused model isn't eligible for a fallback credit.

        - `fallback_has_prefill_claim: boolean or null`

          Whether the accompanying `fallback_credit_token` may be redeemed with the
          appended-assistant retry form. Only set when `fallback_credit_token` is
          present.

          `true`: retry by resending the same request body plus one appended
          `assistant` message whose content is this response's `content` with any
          trailing whitespace stripped from the final text block and unpaired
          `tool_use` blocks omitted (the same appended-turn shape described on
          `fallback_credit_token`), with the token attached. `false`: retry by
          resending the original request body unchanged, with the token attached —
          the appended-assistant form is not available for this refusal (no
          continuable partial content, or the request uses `output_format` or a
          `tool_choice` that forces tool use). One exception: when the request used
          `output_format` or a forced `tool_choice` and the refusal arrived after
          server tools (including MCP connector tools) had already executed, the
          token may not be redeemable by either retry form; if the exact-body retry
          is then rejected with a 400 saying the token must be redeemed by
          continuing the partial response, discard the token and retry without it.

          Advisory: if an appended-assistant retry is rejected with a 400 despite
          `true`, fall back to resending the original request body with the token.

        - `recommended_model: string or null`

          The server's suggested retry target for this refusal. Populated when a fallback attempt could not be made (the fallback model's rate limit was exhausted, or it was overloaded); names the fallback model the caller can retry directly. Null otherwise.

        - `resumption: BetaRefusalStopDetailsResumption or null`

          Whether another model can take over the turn with a token. `null` when the request does not enable `resumption`. When it is set, `fallback_credit_token` and `fallback_has_prefill_claim` are `null`.

          - `BetaResumptionAvailableOnOtherModel object`

            This refusal has a token for another model.

            - `type: "available_on_other_model"`

              default: available_on_other_model

            - `token: string`

              Opaque token that lets another model take over the turn. Send the request again with `model` set to a permitted fallback target of the model that refused, without `fallbacks`, and with `resumption` set to `{"type": "enabled", "token": "..."}`, using this value as the token. To continue the turn, end `messages` in all of the complete blocks of the turn. To start again, send none of them. The token expires 5 minutes after the refusal.

          - `BetaResumptionUnavailable object`

            This stop has no token.

            - `type: "unavailable"`

              default: unavailable

      - `BetaPauseStopDetails object`

        The server paused the turn. The caller continues it by sending the request again with the response's content at the end of `messages` in an `assistant` message. That request also sends the token, or disables `resumption`.

        - `type: "pause_turn"`

          default: pause_turn

        - `resumption: BetaStopDetailsResumption`

          Whether this stop has a token.

          - `BetaResumptionAvailable object`

            This stop has a token.

            - `type: "available"`

              default: available

            - `token: string`

              Opaque token that continues the turn. Send the request again with the response's content at the end of `messages` in an `assistant` message, and `resumption` set to `{"type": "enabled", "token": "..."}`, using this value as the token.

              Store the token and send it back unchanged, within 24 hours. It can be far larger than the rest of the response, and its size and encoding can change.

          - `BetaResumptionUnavailable object`

            This stop has no token.

      - `BetaMaxTokensStopDetails object`

        The response reached `max_tokens`.

        - `type: "max_tokens"`

          default: max_tokens

        - `resumption: BetaStopDetailsResumption`

          Whether this stop has a token.

      - `BetaServerTimeoutStopDetails object`

        The response reached the server timeout.

        - `type: "server_timeout"`

          default: server_timeout

        - `resumption: BetaStopDetailsResumption`

          Whether this stop has a token.

      - `BetaEndTurnStopDetails object`

        The model reached a natural stopping point.

        - `type: "end_turn"`

          default: end_turn

      - `BetaToolUseStopDetails object`

        The model called one or more tools.

        - `type: "tool_use"`

          default: tool_use

      - `BetaStopSequenceStopDetails object`

        The model wrote a stop sequence.

        - `type: "stop_sequence"`

          default: stop_sequence

      - `BetaCompactionStopDetails object`

        The server compacted the conversation.

        - `type: "compaction"`

          default: compaction

      - `BetaModelContextWindowExceededStopDetails object`

        The turn filled the model's context window.

        - `type: "model_context_window_exceeded"`

          default: model_context_window_exceeded

      - `BetaSchemaEnforcementFailedStopDetails object`

        The model's output didn't match your schema.

        - `type: "schema_enforcement_failed"`

          default: schema_enforcement_failed

    - `stop_reason: BetaStopReason or null`

      The reason the response stopped.

      Possible values:

      * `"end_turn"`: The model reached a natural stopping point.
      * `"max_tokens"`: The response reached your `max_tokens` limit or the model's maximum.
      * `"stop_sequence"`: The model generated one of your `stop_sequences`.
      * `"tool_use"`: The model called one or more tools.
      * `"pause_turn"`: The API paused a long-running turn. To continue, send the response back as-is in another request.
      * `"refusal"`: Streaming classifiers intervened to handle a possible policy violation.
      * `"model_context_window_exceeded"`: The model reached its context window limit.
      * `"schema_enforcement_failed"`: The model's output didn't match the schema of your output format or strict tool. Discard the response, and don't run its tool calls.

      This value is null only in the `message_start` event of a streaming response.

      - `"end_turn"`

      - `"max_tokens"`

      - `"stop_sequence"`

      - `"tool_use"`

      - `"pause_turn"`

      - `"server_timeout"`

      - `"compaction"`

      - `"refusal"`

      - `"model_context_window_exceeded"`

      - `"schema_enforcement_failed"`

    - `stop_sequence: string or null`

      Which custom stop sequence was generated, if any.

      This value will be a non-null string if one of your custom stop sequences was generated.

    - `usage: BetaUsage`

      Billing and rate-limit usage.

      Anthropic's API bills and rate-limits by token counts, as tokens represent the underlying cost to our systems.

      Under the hood, the API transforms requests into a format suitable for the model. The model's output then goes through a parsing stage before becoming an API response. As a result, the token counts in `usage` will not match one-to-one with the exact visible content of an API request or response.

      For example, `output_tokens` will be non-zero, even for an empty string response from Claude.

      Total input tokens in a request is the summation of `input_tokens`, `cache_creation_input_tokens`, and `cache_read_input_tokens`.

      - `cache_creation: BetaCacheCreation or null`

        Breakdown of cached tokens by TTL

        - `ephemeral_1h_input_tokens: number`

          The number of input tokens used to create the 1 hour cache entry.

          default: 0, minimum: 0

        - `ephemeral_5m_input_tokens: number`

          The number of input tokens used to create the 5 minute cache entry.

          default: 0, minimum: 0

      - `cache_creation_input_tokens: number or null`

        The number of input tokens used to create the cache entry.

        minimum: 0

      - `cache_read_input_tokens: number or null`

        The number of input tokens read from the cache.

        minimum: 0

      - `fallback_credit: BetaFallbackCreditUsage or null`

        Outcome of the `fallback_credit_token` presented on this request.

        Present on every response to a non-batch request that carried a
        `fallback_credit_token`, in either redemption mode; absent otherwise (batch
        items accept and ignore the token and carry no outcome object).

        - `status: BetaFallbackCreditRedeemed or BetaFallbackCreditNotApplied`

          Whether the fallback-credit reprice was applied to this response's billing.

          A union discriminated on `type`. `redeemed`: the retry is billed as if
          the conversation had been on the retry model all along — including when the
          resulting shift is zero because there was nothing to move. `not_applied`:
          no reprice was applied; the arm's `reason` says why.

          - `BetaFallbackCreditRedeemed object`

            The reprice was applied: the retry is billed as if the conversation
            had been on the retry model all along.

            - `type: "redeemed"`

              default: redeemed

          - `BetaFallbackCreditNotApplied object`

            No reprice was applied; `reason` says why.

            - `type: "not_applied"`

              default: not_applied

            - `reason: "body_mismatch" or "continuation_excluded" or "continuation_only" or 9 more`

              Why the reprice was not applied.

              A closed enum; additions to the redemption-check vocabulary arrive as
              deliberate schema updates.

              - `"body_mismatch"`

              - `"continuation_excluded"`

              - `"continuation_only"`

              - `"expired"`

              - `"invalid_target_model"`

              - `"not_enabled"`

              - `"reprice_unavailable"`

              - `"temporarily_unavailable"`

              - `"variant_fields_present"`

              - `"wrong_organization"`

              - `"wrong_platform"`

              - `"wrong_workspace"`

            - `remove_to_redeem: optional array of string or null`

              Request fields to remove before retrying, so the retry can redeem this
              token.

              Present exactly when `reason` is `variant_fields_present` — never null,
              never an empty array; absent otherwise. Fields are named only from your own request, and only after
              the sealed variant hash matched. A served best-effort retry has already
              been billed at normal price; nothing redeems retroactively, but a corrected
              re-send inside the token's five-minute window can still redeem.

      - `inference_geo: string or null`

        The geographic region where inference was performed for this request.

      - `input_tokens: number`

        The number of input tokens which were used.

        minimum: 0

      - `iterations: BetaIterationsUsage or null`

        Per-iteration token usage breakdown.

        Each entry represents one sampling iteration, with its own input/output token counts and cache statistics, discriminated by `type`. For `message` entries (model sampling iterations, such as the turns of a server-side tool use loop), this allows you to:

        - Calculate the context window size from the last `message` entry
        - Understand token accumulation across server-side tool use loops

        A `compaction` entry reports the token usage of the compaction operation itself — the server-side request that summarizes the context being closed — NOT the size of the context that was compacted away, and its token counts can be much smaller than that closed context (for example, a compaction that closes a ~200k-token context can report only a few thousand tokens). Do not derive the context window size from a `compaction` entry, even when it is the last entry. A `compaction` entry's tokens are not included in the top-level `usage` fields. When an input-token trigger is in effect (the default — 150,000 tokens unless configured otherwise), each `compaction` entry closes a context that had reached at least that threshold, though the context can exceed it by the final iteration's output and tool results.

        - `BetaMessageIterationUsage object`

          Token usage for a sampling iteration.

          - `type: "message"`

            Usage for a sampling iteration

            default: message

          - `cache_creation: BetaCacheCreation or null`

            Breakdown of cached tokens by TTL

          - `cache_creation_input_tokens: number`

            The number of input tokens used to create the cache entry.

            default: 0, minimum: 0

          - `cache_read_input_tokens: number`

            The number of input tokens read from the cache.

            default: 0, minimum: 0

          - `input_tokens: number`

            The number of input tokens which were used.

            minimum: 0

          - `model: Model or null`

            The model that will complete your prompt.

            See [models](https://docs.anthropic.com/en/docs/models-overview) for additional details and options.

          - `output_tokens: number`

            The number of output tokens which were used.

            minimum: 0

        - `BetaCompactionIterationUsage object`

          Token usage for a compaction iteration.

          - `type: "compaction"`

            Usage for a compaction iteration

            default: compaction

          - `cache_creation: BetaCacheCreation or null`

            Breakdown of cached tokens by TTL

          - `cache_creation_input_tokens: number`

            The number of input tokens used to create the cache entry.

            default: 0, minimum: 0

          - `cache_read_input_tokens: number`

            The number of input tokens read from the cache.

            default: 0, minimum: 0

          - `input_tokens: number`

            The number of input tokens which were used.

            minimum: 0

          - `output_tokens: number`

            The number of output tokens which were used.

            minimum: 0

        - `BetaAdvisorMessageIterationUsage object`

          Token usage for an advisor sub-inference iteration.

          - `type: "advisor_message"`

            Usage for an advisor sub-inference iteration

            default: advisor_message

          - `cache_creation: BetaCacheCreation or null`

            Breakdown of cached tokens by TTL

          - `cache_creation_input_tokens: number`

            The number of input tokens used to create the cache entry.

            default: 0, minimum: 0

          - `cache_read_input_tokens: number`

            The number of input tokens read from the cache.

            default: 0, minimum: 0

          - `input_tokens: number`

            The number of input tokens which were used.

            minimum: 0

          - `model: Model`

            The model that will complete your prompt.

            See [models](https://docs.anthropic.com/en/docs/models-overview) for additional details and options.

          - `output_tokens: number`

            The number of output tokens which were used.

            minimum: 0

        - `BetaFallbackMessageIterationUsage object`

          Token usage for the fallback-model attempt of a server-side fallback request.

          The terminal entry of a fallback-served turn: when a fallback hop's
          output is the returned message, the entry for the iteration that
          completed it carries this type in place of `message`. A declined hop
          and the serving hop's earlier tool-loop iterations produce `message`
          entries. Whether a fallback model served the response is signalled by
          the presence of this entry in `usage.iterations`.

          - `type: "fallback_message"`

            Usage for the fallback-model attempt that served the response

            default: fallback_message

          - `cache_creation: BetaCacheCreation or null`

            Breakdown of cached tokens by TTL

          - `cache_creation_input_tokens: number`

            The number of input tokens used to create the cache entry.

            default: 0, minimum: 0

          - `cache_read_input_tokens: number`

            The number of input tokens read from the cache.

            default: 0, minimum: 0

          - `input_tokens: number`

            The number of input tokens which were used.

            minimum: 0

          - `model: Model`

            The model that will complete your prompt.

            See [models](https://docs.anthropic.com/en/docs/models-overview) for additional details and options.

          - `output_tokens: number`

            The number of output tokens which were used.

            minimum: 0

      - `output_tokens: number`

        The number of output tokens which were used.

        minimum: 0

      - `output_tokens_details: BetaOutputTokensDetails or null`

        Breakdown of output tokens by category.

        `output_tokens` remains the inclusive, authoritative total used for billing.
        This object provides a read-only decomposition for observability — for example,
        how many of the billed output tokens were spent on internal reasoning that may
        have been summarized before being returned to you.

        - `thinking_tokens: number`

          Number of output tokens the model generated as internal reasoning, including
          the thinking-block delimiter tokens.

          Reflects the raw reasoning the model produced, not the (possibly shorter)
          summarized thinking text returned in the response body. It may differ from the model's exact
          generation count by a small number of tokens. Always ≤ `output_tokens`;
          `output_tokens - thinking_tokens` approximates the non-reasoning output.

          default: 0, minimum: 0

      - `server_tool_use: BetaServerToolUsage or null`

        The number of server tool requests.

        - `web_fetch_requests: number`

          The number of web fetch tool requests.

          default: 0, minimum: 0

        - `web_search_requests: number`

          The number of web search tool requests.

          default: 0, minimum: 0

      - `service_tier: "standard" or "priority" or "batch" or null`

        If the request used the priority, standard, or batch tier.

        - `"standard"`

        - `"priority"`

        - `"batch"`

      - `speed: "standard" or "fast" or null`

        The inference speed mode used for this request.

        - `"standard"`

        - `"fast"`

    - `incomplete_content: optional array of BetaIncompleteContentBlock`

      The block that was left out of `content` because the response stopped before the block finished. `[]` when no block was left out or the block is not shown, and in `message_start`: a streaming client builds the list from the block that closes with `incomplete: true`. Do not send an item back in a request.

      - `BetaIncompleteTextBlock object`

        - `type: "incomplete_text"`

          default: incomplete_text

        - `citations: array of BetaTextCitation or null`

          - `BetaCitationCharLocation object`

          - `BetaCitationPageLocation object`

          - `BetaCitationContentBlockLocation object`

          - `BetaCitationsWebSearchResultLocation object`

          - `BetaCitationSearchResultLocation object`

        - `text: string`

      - `BetaIncompleteThinkingBlock object`

        - `type: "incomplete_thinking"`

          default: incomplete_thinking

        - `thinking: string`

      - `BetaIncompleteToolUseBlock object`

        - `type: "incomplete_tool_use"`

          default: incomplete_tool_use

        - `name: string`

        - `partial_json: string`

          The input so far. It can be empty, and it can be invalid JSON.

        - `tool_use_id: string`

        - `toolset_name: string or null`

        - `caller: optional BetaToolUseCaller`

          Which party invoked the tool call: the model directly, or a server tool on its behalf.

          - `BetaDirectCaller object`

            Tool invocation directly from the model.

          - `BetaServerToolCaller object`

            Tool invocation generated by a server-side tool.

          - `BetaServerToolCaller20260120 object`

      - `BetaIncompleteServerToolUseBlock object`

        - `type: "incomplete_server_tool_use"`

          default: incomplete_server_tool_use

        - `name: string`

        - `partial_json: string`

          The input so far. It can be empty, and it can be invalid JSON.

        - `tool_use_id: string`

        - `caller: optional BetaToolUseCaller`

          Which party invoked the tool call: the model directly, or a server tool on its behalf.

      - `BetaIncompleteMCPToolUseBlock object`

        - `type: "incomplete_mcp_tool_use"`

          default: incomplete_mcp_tool_use

        - `name: string`

        - `partial_json: string`

          The input so far. It can be empty, and it can be invalid JSON.

        - `server_name: string`

        - `tool_use_id: string`

    - `input_transformations: optional array of BetaInputTransformation or null`

      Changes the API made to the request's input before showing it to the model,
      and blocks that failed a binding check but were left unchanged: one entry per
      block, in request order. Two entry types today. `thinking_dropped` — a
      `thinking`, `redacted_thinking` or `connector_text` block from the request's
      `messages` that was removed from the prompt instead of being shown to the
      model because it failed a binding check. `thinking_mismatch_allowed` — a
      `thinking` or `redacted_thinking` block that failed the conversation check
      (the conversation before it differs from the one it was created in, or it
      carries no record of one on a model that requires it) and was shown to the
      model all the same, because that check is not enforced for this request.
      More entry types may be added over time; ignore types you do not recognize.

      Requires `anthropic-beta: thinking-binding-controls-2026-08-01`. With this
      header, models that support extended thinking always return this array, even
      if it's empty (`[]`). Without the header, the API can still remove blocks but
      won't report them. Removed blocks don't count toward `usage.input_tokens`;
      blocks left in place do. When streaming, the array arrives in `message_start`.
      If a `message_delta` event sends the array again, use the last copy. After a
      mid-stream server-side model fallback, that copy lists the entries for the
      model that served the response.

      - `BetaThinkingDroppedInputTransformation object`

        - `type: "thinking_dropped"`

          Always `thinking_dropped` for this entry type.

          default: thinking_dropped

        - `path: string`

          Where the removed block was in your request, as `messages.{i}.content.{j}`:
          `i` indexes the `messages` array you sent and `j` that message's `content`
          array — the same form error messages use.

        - `reason: "model_binding_mismatch" or "prefix_binding_mismatch" or "organization_binding_mismatch" or "end_user_binding_mismatch"`

          Which binding check removed the block: `model_binding_mismatch` — it was
          created by a model whose reasoning the requested model may not read;
          `prefix_binding_mismatch` — the conversation before it differs from the
          conversation it was created in (the rest of that turn's consecutive thinking
          blocks are removed with it, each with this reason);
          `organization_binding_mismatch` — it was created under a different
          organization (an Anthropic organization, AWS account or Google Cloud project)
          and this organization is not one of its additional organizations;
          `end_user_binding_mismatch` — it was created for a different end user, or
          was removed by the consumer-organization binding. A block that would fail
          several checks reports one reason, in this order of precedence:
          `organization_binding_mismatch`, `end_user_binding_mismatch`,
          `model_binding_mismatch`, `prefix_binding_mismatch`.

          - `"model_binding_mismatch"`

          - `"prefix_binding_mismatch"`

          - `"organization_binding_mismatch"`

          - `"end_user_binding_mismatch"`

      - `BetaThinkingMismatchAllowedInputTransformation object`

        - `type: "thinking_mismatch_allowed"`

          Always `thinking_mismatch_allowed` for this entry type.

          default: thinking_mismatch_allowed

        - `path: string`

          Where the block is in your request, as `messages.{i}.content.{j}`:
          `i` indexes the `messages` array you sent and `j` that message's `content`
          array — the same form error messages use.

        - `reason: "model_binding_mismatch" or "prefix_binding_mismatch" or "organization_binding_mismatch" or "end_user_binding_mismatch"`

          Which binding check the block failed; the block was shown to the model all
          the same. Always `prefix_binding_mismatch` today — the conversation before
          the block differs from the conversation it was created in, or the block
          carries no record of one on a model that requires it. Were the check
          enforced for this request, the block would have been removed or the request
          rejected (`thinking.block_binding.prefix_mismatch_behavior`). A removal also
          takes the rest of that turn's consecutive thinking blocks, whereas here each
          block is checked on its own, so `thinking_mismatch_allowed` entries are a
          lower bound on what enforcement would remove.

          - `"model_binding_mismatch"`

          - `"prefix_binding_mismatch"`

          - `"organization_binding_mismatch"`

          - `"end_user_binding_mismatch"`

### Beta Raw Message Stop Event

- `BetaRawMessageStopEvent object`

  - `type: "message_stop"`

    default: message_stop

### Beta Raw Message Stream Event

- `BetaRawMessageStreamEvent = BetaRawMessageStartEvent or BetaRawMessageDeltaEvent or BetaRawMessageStopEvent or 3 more`

  - `BetaRawMessageStartEvent object`

    - `type: "message_start"`

      default: message_start

    - `message: BetaMessage`

      - `type: "message"`

        Object type.

        For Messages, this is always `"message"`.

        default: message

      - `id: string`

        Unique object identifier.

        The format and length of IDs may change over time.

      - `container: BetaContainer or null`

        Information about the container used in this request.

        This will be non-null if a container tool (e.g. code execution) was used.

        - `id: string`

          Identifier for the container used in this request

        - `expires_at: string`

          The time at which the container will expire.

          format: date-time

        - `skills: array of BetaContainerSkill or null`

          Skills loaded in the container

          - `type: "anthropic" or "custom"`

            Type of skill - either 'anthropic' (built-in) or 'custom' (user-defined)

            - `"anthropic"`

            - `"custom"`

          - `skill_id: string`

            Skill ID

            minLength: 1, maxLength: 64

          - `version: string`

            The resolved version: a skill version ID for custom skills.

            minLength: 1, maxLength: 64

      - `content: array of BetaContentBlock`

        Content generated by the model.

        This is an array of content blocks, each of which has a `type` that determines its shape.

        Example:

        ```json
        [{"type": "text", "text": "Hi, I'm Claude."}]
        ```

        If the request input `messages` ended with an `assistant` turn, then the response `content` will continue directly from that last turn. You can use this to constrain the model's output.

        For example, if the input `messages` were:

        ```json
        [
          {"role": "user", "content": "What's the Greek name for Sun? (A) Sol (B) Helios (C) Sun"},
          {"role": "assistant", "content": "The best answer is ("}
        ]
        ```

        Then the response `content` might be:

        ```json
        [{"type": "text", "text": "B)"}]
        ```

        - `BetaTextBlock object`

          - `type: "text"`

            default: text

          - `citations: array of BetaTextCitation or null`

            Citations supporting the text block.

            The type of citation returned will depend on the type of document being cited. Citing a PDF results in `page_location`, plain text results in `char_location`, and content document results in `content_block_location`.

            - `BetaCitationCharLocation object`

              - `type: "char_location"`

                default: char_location

              - `cited_text: string`

              - `document_index: number`

                minimum: 0

              - `document_title: string or null`

              - `end_char_index: number`

              - `file_id: string or null`

              - `start_char_index: number`

                minimum: 0

            - `BetaCitationPageLocation object`

              - `type: "page_location"`

                default: page_location

              - `cited_text: string`

              - `document_index: number`

                minimum: 0

              - `document_title: string or null`

              - `end_page_number: number`

              - `file_id: string or null`

              - `start_page_number: number`

                minimum: 1

            - `BetaCitationContentBlockLocation object`

              - `type: "content_block_location"`

                default: content_block_location

              - `cited_text: string`

                The full text of the cited block range, concatenated.

                Always equals the contents of `content[start_block_index:end_block_index]` joined together. The text block is the minimal citable unit; this field is never a substring of a single block. Not counted toward output tokens, and not counted toward input tokens when sent back in subsequent turns.

              - `document_index: number`

                minimum: 0

              - `document_title: string or null`

              - `end_block_index: number`

                Exclusive 0-based end index of the cited block range in the source's `content` array.

                Always greater than `start_block_index`; a single-block citation has `end_block_index = start_block_index + 1`.

              - `file_id: string or null`

              - `start_block_index: number`

                0-based index of the first cited block in the source's `content` array.

                minimum: 0

            - `BetaCitationsWebSearchResultLocation object`

              - `type: "web_search_result_location"`

                default: web_search_result_location

              - `cited_text: string`

              - `encrypted_index: string`

              - `title: string or null`

                maxLength: 512

              - `url: string`

            - `BetaCitationSearchResultLocation object`

              - `type: "search_result_location"`

                default: search_result_location

              - `cited_text: string`

                The full text of the cited block range, concatenated.

                Always equals the contents of `content[start_block_index:end_block_index]` joined together. The text block is the minimal citable unit; this field is never a substring of a single block. Not counted toward output tokens, and not counted toward input tokens when sent back in subsequent turns.

              - `end_block_index: number`

                Exclusive 0-based end index of the cited block range in the source's `content` array.

                Always greater than `start_block_index`; a single-block citation has `end_block_index = start_block_index + 1`.

              - `search_result_index: number`

                0-based index of the cited search result among all `search_result` content blocks in the request, in the order they appear across messages and tool results.

                Counted separately from `document_index`; server-side web search results are not included in this count.

                minimum: 0

              - `source: string`

              - `start_block_index: number`

                0-based index of the first cited block in the source's `content` array.

                minimum: 0

              - `title: string or null`

          - `text: string`

        - `BetaThinkingBlock object`

          - `type: "thinking"`

            default: thinking

          - `signature: string`

            A value used to verify that this thinking block was generated by Claude when it is passed back to the API.

            This is an opaque field and should not be interpreted or parsed. When passing thinking blocks back to the API (required when using tools with extended thinking), pass them back exactly as received, with this field intact.

            See [extended thinking](https://platform.claude.com/docs/en/build-with-claude/extended-thinking?sdk=http) for details.

          - `thinking: string`

            The text of Claude's thinking process for this block.

        - `BetaRedactedThinkingBlock object`

          - `type: "redacted_thinking"`

            default: redacted_thinking

          - `data: string`

            The contents of this redacted thinking block, returned when portions of the model's thinking were safety-redacted. This field is opaque and encrypted, with no readable content.

            Pass `redacted_thinking` blocks back to the API unchanged when continuing a multi-turn conversation.

            See [extended thinking](https://platform.claude.com/docs/en/build-with-claude/extended-thinking?sdk=http#redacted-thinking-blocks) for details.

        - `BetaToolUseBlock object`

          - `type: "tool_use"`

            default: tool_use

          - `id: string`

            pattern: ^[a-zA-Z0-9_-]+$

          - `input: map[unknown]`

          - `name: string`

            minLength: 1

          - `caller: optional BetaDirectCaller or BetaServerToolCaller or BetaServerToolCaller20260120`

            - `BetaDirectCaller object`

              Tool invocation directly from the model.

              - `type: "direct"`

            - `BetaServerToolCaller object`

              Tool invocation generated by a server-side tool.

              - `type: "code_execution_20250825"`

              - `tool_id: string`

                pattern: ^srvtoolu_[a-zA-Z0-9_]+$

            - `BetaServerToolCaller20260120 object`

              - `type: "code_execution_20260120"`

              - `tool_id: string`

                pattern: ^srvtoolu_[a-zA-Z0-9_]+$

          - `toolset_name: optional string or null`

            For a toolset member tool_use, the toolset family.

            minLength: 1, maxLength: 64, pattern: ^[a-zA-Z0-9_-]+$

        - `BetaServerToolUseBlock object`

          - `type: "server_tool_use"`

            default: server_tool_use

          - `id: string`

            pattern: ^srvtoolu_[a-zA-Z0-9_]+$

          - `input: map[unknown]`

          - `name: "advisor" or "web_search" or "web_fetch" or 5 more`

            - `"advisor"`

            - `"web_search"`

            - `"web_fetch"`

            - `"code_execution"`

            - `"bash_code_execution"`

            - `"text_editor_code_execution"`

            - `"tool_search_tool_regex"`

            - `"tool_search_tool_bm25"`

          - `caller: optional BetaDirectCaller or BetaServerToolCaller or BetaServerToolCaller20260120`

            - `BetaDirectCaller object`

              Tool invocation directly from the model.

            - `BetaServerToolCaller object`

              Tool invocation generated by a server-side tool.

            - `BetaServerToolCaller20260120 object`

        - `BetaWebSearchToolResultBlock object`

          - `type: "web_search_tool_result"`

            default: web_search_tool_result

          - `content: BetaWebSearchToolResultBlockContent`

            - `BetaWebSearchToolResultErrorObject object`

              - `type: "web_search_tool_result_error"`

                default: web_search_tool_result_error

              - `error_code: BetaWebSearchToolResultErrorCode`

                - `"invalid_tool_input"`

                - `"unavailable"`

                - `"max_uses_exceeded"`

                - `"too_many_requests"`

                - `"query_too_long"`

                - `"request_too_large"`

            - `array of BetaWebSearchResultBlock`

              - `type: "web_search_result"`

                default: web_search_result

              - `encrypted_content: string`

              - `page_age: string or null`

              - `title: string`

              - `url: string`

          - `tool_use_id: string`

            pattern: ^srvtoolu_[a-zA-Z0-9_]+$

          - `caller: optional BetaDirectCaller or BetaServerToolCaller or BetaServerToolCaller20260120`

            - `BetaDirectCaller object`

              Tool invocation directly from the model.

            - `BetaServerToolCaller object`

              Tool invocation generated by a server-side tool.

            - `BetaServerToolCaller20260120 object`

        - `BetaWebFetchToolResultBlock object`

          - `type: "web_fetch_tool_result"`

            default: web_fetch_tool_result

          - `content: BetaWebFetchToolResultErrorBlock or BetaWebFetchBlock`

            - `BetaWebFetchToolResultErrorBlock object`

              - `type: "web_fetch_tool_result_error"`

                default: web_fetch_tool_result_error

              - `error_code: BetaWebFetchToolResultErrorCode`

                - `"invalid_tool_input"`

                - `"url_too_long"`

                - `"url_not_allowed"`

                - `"url_not_in_prior_context"`

                - `"url_not_accessible"`

                - `"unsupported_content_type"`

                - `"too_many_requests"`

                - `"max_uses_exceeded"`

                - `"unavailable"`

                - `"content_too_large"`

            - `BetaWebFetchBlock object`

              - `type: "web_fetch_result"`

                default: web_fetch_result

              - `content: BetaDocumentBlock`

                - `type: "document"`

                  default: document

                - `citations: BetaCitationConfig or null`

                  Citation configuration for the document

                  - `enabled: boolean`

                    default: false

                - `source: BetaBase64PDFSource or BetaPlainTextSource`

                  - `BetaBase64PDFSource object`

                    - `type: "base64"`

                    - `data: string`

                      format: byte

                    - `media_type: "application/pdf"`

                  - `BetaPlainTextSource object`

                    - `type: "text"`

                    - `data: string`

                    - `media_type: "text/plain"`

                - `title: string or null`

                  The title of the document

              - `retrieved_at: string or null`

                ISO 8601 timestamp when the content was retrieved

              - `url: string`

                Fetched content URL

          - `tool_use_id: string`

            pattern: ^srvtoolu_[a-zA-Z0-9_]+$

          - `caller: optional BetaDirectCaller or BetaServerToolCaller or BetaServerToolCaller20260120`

            - `BetaDirectCaller object`

              Tool invocation directly from the model.

            - `BetaServerToolCaller object`

              Tool invocation generated by a server-side tool.

            - `BetaServerToolCaller20260120 object`

        - `BetaAdvisorToolResultBlock object`

          - `type: "advisor_tool_result"`

            default: advisor_tool_result

          - `content: BetaAdvisorToolResultErrorObject or BetaAdvisorResultBlock or BetaAdvisorRedactedResultBlock`

            - `BetaAdvisorToolResultErrorObject object`

              - `type: "advisor_tool_result_error"`

                default: advisor_tool_result_error

              - `error_code: "max_uses_exceeded" or "prompt_too_long" or "too_many_requests" or 4 more`

                - `"max_uses_exceeded"`

                - `"prompt_too_long"`

                - `"too_many_requests"`

                - `"overloaded"`

                - `"unavailable"`

                - `"execution_time_exceeded"`

                - `"model_not_found"`

            - `BetaAdvisorResultBlock object`

              - `type: "advisor_result"`

                default: advisor_result

              - `stop_reason: string or null`

                The advisor sub-inference's stop reason (same values as the top-level message `stop_reason`). `max_tokens` indicates the advisor's output was truncated at the tool's `max_tokens` value or the advisor model's policy cap.

              - `text: string`

            - `BetaAdvisorRedactedResultBlock object`

              - `type: "advisor_redacted_result"`

                default: advisor_redacted_result

              - `encrypted_content: string`

                Opaque blob containing the advisor's output. Round-trip verbatim; do not inspect or modify.

              - `stop_reason: string or null`

                The advisor sub-inference's stop reason (same values as the top-level message `stop_reason`).

          - `tool_use_id: string`

            pattern: ^srvtoolu_[a-zA-Z0-9_]+$

        - `BetaCodeExecutionToolResultBlock object`

          - `type: "code_execution_tool_result"`

            default: code_execution_tool_result

          - `content: BetaCodeExecutionToolResultBlockContent`

            - `BetaCodeExecutionToolResultErrorObject object`

              - `type: "code_execution_tool_result_error"`

                default: code_execution_tool_result_error

              - `error_code: BetaCodeExecutionToolResultErrorCode`

                - `"invalid_tool_input"`

                - `"unavailable"`

                - `"too_many_requests"`

                - `"execution_time_exceeded"`

            - `BetaCodeExecutionResultBlock object`

              - `type: "code_execution_result"`

                default: code_execution_result

              - `content: array of BetaCodeExecutionOutputBlock`

                - `type: "code_execution_output"`

                  default: code_execution_output

                - `file_id: string`

              - `return_code: number`

              - `stderr: string`

              - `stdout: string`

            - `BetaEncryptedCodeExecutionResultBlock object`

              The output and exit code of Python code that Claude ran with the code execution tool, with standard output in encrypted form.

              The API returns this block in place of `code_execution_result` when the code called the web search tool.

              See the [programmatic tool calling guide](https://platform.claude.com/docs/en/agents-and-tools/tool-use/programmatic-tool-calling?sdk=http) to learn more about programmatic tool calling.

              - `type: "encrypted_code_execution_result"`

                default: encrypted_code_execution_result

              - `content: array of BetaCodeExecutionOutputBlock`

                - `type: "code_execution_output"`

                  default: code_execution_output

                - `file_id: string`

              - `encrypted_stdout: string`

              - `return_code: number`

              - `stderr: string`

          - `tool_use_id: string`

            pattern: ^srvtoolu_[a-zA-Z0-9_]+$

        - `BetaBashCodeExecutionToolResultBlock object`

          - `type: "bash_code_execution_tool_result"`

            default: bash_code_execution_tool_result

          - `content: BetaBashCodeExecutionToolResultErrorObject or BetaBashCodeExecutionResultBlock`

            - `BetaBashCodeExecutionToolResultErrorObject object`

              - `type: "bash_code_execution_tool_result_error"`

                default: bash_code_execution_tool_result_error

              - `error_code: "invalid_tool_input" or "unavailable" or "too_many_requests" or 2 more`

                - `"invalid_tool_input"`

                - `"unavailable"`

                - `"too_many_requests"`

                - `"execution_time_exceeded"`

                - `"output_file_too_large"`

            - `BetaBashCodeExecutionResultBlock object`

              - `type: "bash_code_execution_result"`

                default: bash_code_execution_result

              - `content: array of BetaBashCodeExecutionOutputBlock`

                - `type: "bash_code_execution_output"`

                  default: bash_code_execution_output

                - `file_id: string`

              - `return_code: number`

              - `stderr: string`

              - `stdout: string`

          - `tool_use_id: string`

            pattern: ^srvtoolu_[a-zA-Z0-9_]+$

        - `BetaTextEditorCodeExecutionToolResultBlock object`

          - `type: "text_editor_code_execution_tool_result"`

            default: text_editor_code_execution_tool_result

          - `content: BetaTextEditorCodeExecutionToolResultErrorObject or BetaTextEditorCodeExecutionViewResultBlock or BetaTextEditorCodeExecutionCreateResultBlock or BetaTextEditorCodeExecutionStrReplaceResultBlock`

            - `BetaTextEditorCodeExecutionToolResultErrorObject object`

              - `type: "text_editor_code_execution_tool_result_error"`

                default: text_editor_code_execution_tool_result_error

              - `error_code: "invalid_tool_input" or "unavailable" or "too_many_requests" or 2 more`

                - `"invalid_tool_input"`

                - `"unavailable"`

                - `"too_many_requests"`

                - `"execution_time_exceeded"`

                - `"file_not_found"`

              - `error_message: string or null`

            - `BetaTextEditorCodeExecutionViewResultBlock object`

              - `type: "text_editor_code_execution_view_result"`

                default: text_editor_code_execution_view_result

              - `content: string`

              - `file_type: "text" or "image" or "pdf"`

                - `"text"`

                - `"image"`

                - `"pdf"`

              - `num_lines: number or null`

              - `start_line: number or null`

              - `total_lines: number or null`

            - `BetaTextEditorCodeExecutionCreateResultBlock object`

              - `type: "text_editor_code_execution_create_result"`

                default: text_editor_code_execution_create_result

              - `is_file_update: boolean`

            - `BetaTextEditorCodeExecutionStrReplaceResultBlock object`

              - `type: "text_editor_code_execution_str_replace_result"`

                default: text_editor_code_execution_str_replace_result

              - `lines: array of string or null`

              - `new_lines: number or null`

              - `new_start: number or null`

              - `old_lines: number or null`

              - `old_start: number or null`

          - `tool_use_id: string`

            pattern: ^srvtoolu_[a-zA-Z0-9_]+$

        - `BetaToolSearchToolResultBlock object`

          - `type: "tool_search_tool_result"`

            default: tool_search_tool_result

          - `content: BetaToolSearchToolResultErrorObject or BetaToolSearchToolSearchResultBlock`

            - `BetaToolSearchToolResultErrorObject object`

              - `type: "tool_search_tool_result_error"`

                default: tool_search_tool_result_error

              - `error_code: "invalid_tool_input" or "unavailable" or "too_many_requests" or "execution_time_exceeded"`

                - `"invalid_tool_input"`

                - `"unavailable"`

                - `"too_many_requests"`

                - `"execution_time_exceeded"`

              - `error_message: string or null`

            - `BetaToolSearchToolSearchResultBlock object`

              - `type: "tool_search_tool_search_result"`

                default: tool_search_tool_search_result

              - `tool_references: array of BetaToolReferenceBlock`

                - `type: "tool_reference"`

                  default: tool_reference

                - `tool_name: string`

                  minLength: 1, maxLength: 256, pattern: ^[a-zA-Z0-9_-]{1,256}$

          - `tool_use_id: string`

            pattern: ^srvtoolu_[a-zA-Z0-9_]+$

        - `BetaMCPToolUseBlock object`

          - `type: "mcp_tool_use"`

            default: mcp_tool_use

          - `id: string`

            pattern: ^[a-zA-Z0-9_-]+$

          - `input: map[unknown]`

          - `name: string`

            The name of the MCP tool

          - `server_name: string`

            The name of the MCP server

        - `BetaMCPToolResultBlock object`

          - `type: "mcp_tool_result"`

            default: mcp_tool_result

          - `content: string or array of BetaMCPToolResultContent`

            - `string`

            - `BetaMCPToolResultBlockContent = array of BetaMCPToolResultContent`

              - `BetaTextBlock object`

              - `BetaMCPToolResultImageBlock object`

                An image that an MCP tool returned. A `text` block takes the place of an image that is left out.

                - `type: "image"`

                  default: image

                - `source: BetaBase64ImageSource`

                  The image's media type and base64 data.

                  - `BetaBase64ImageSource object`

                    - `type: "base64"`

                    - `data: string`

                      format: byte

                    - `media_type: "image/jpeg" or "image/png" or "image/gif" or "image/webp"`

                      - `"image/jpeg"`

                      - `"image/png"`

                      - `"image/gif"`

                      - `"image/webp"`

          - `is_error: boolean`

            default: false

          - `tool_use_id: string`

            pattern: ^[a-zA-Z0-9_-]+$

        - `BetaContainerUploadBlock object`

          Response model for a file uploaded to the container.

          - `type: "container_upload"`

            default: container_upload

          - `file_id: string`

        - `BetaCompactionBlock object`

          A summary that stands in for the messages it summarizes.

          A block that carries a `signature` (the compact-2026-09-04 beta) never has
          null content. A block without a `signature` has null content when no
          summary was produced. A block with null content can be sent back as
          returned, and the server ignores it.

          - `type: "compaction"`

            default: compaction

          - `content: string or null`

            The summary text, or null when no summary was produced. Never null on a block that carries a `signature`.

          - `encrypted_content: string or null`

            Opaque metadata from prior compaction, to be round-tripped verbatim

          - `signature: optional string or null`

            Signature over the summary, to be sent back with the block verbatim

          - `tool_changes: optional array of BetaResponseToolAdditionBlock or BetaResponseToolRemovalBlock or null`

            Under compact-2026-09-04, the `tool_addition` and `tool_removal` blocks that take the request's `tools` to the tool set in effect when the summarized messages end. Absent, never `[]`, when those messages held no tool block or the server did not record the changes. The request's `tools` then apply after the summary, and a caller that still needs the changes sends them itself in a `role: "system"` message after the block. Send the block back unchanged. `null` and `[]` sent back mean absent.

            - `BetaResponseToolAdditionBlock object`

              An entry of a `compaction` block's `tool_changes`: a tool the
              compacted range made available, as a reference to a `tools` entry or
              MCP toolset, or as the tool definition in effect at the end of the
              range, by value. Send it back unchanged.

              - `type: "tool_addition"`

                default: tool_addition

              - `tool: BetaResponseToolChangeToolReference or BetaResponseToolChangeMCPToolReference or BetaResponseToolChangeMCPToolsetReference or BetaToolChangeToolDefinition`

                The tool made available: a reference to a `tools` entry or MCP toolset, or a `tool_definition` carrying the definition by value.

                - `BetaResponseToolChangeToolReference object`

                  Reference to a single tool, by the name the model uses to call it, as
                  a `compaction` block's `tool_changes` entry reports it: a tool
                  declared in `tools` or defined by an earlier `tool_addition` block.
                  Send it back unchanged with the block.

                  - `type: "tool_reference"`

                    default: tool_reference

                  - `name: string`

                - `BetaResponseToolChangeMCPToolReference object`

                  Reference to a single MCP tool, by its server and its name on that
                  server, as a `compaction` block's `tool_changes` entry reports it.
                  Send it back unchanged with the block.

                  - `type: "mcp_tool_reference"`

                    default: mcp_tool_reference

                  - `name: string`

                  - `server_name: string`

                - `BetaResponseToolChangeMCPToolsetReference object`

                  Reference to every tool in the named MCP server's toolset, as a
                  `compaction` block's `tool_changes` entry reports it. Send it back
                  unchanged with the block.

                  - `type: "mcp_toolset_reference"`

                    default: mcp_toolset_reference

                  - `server_name: string`

                - `BetaToolChangeToolDefinition object`

                  A tool defined by value, as a `compaction` block's `tool_changes` entry
                  reports it: `definition` is the tool's definition as it was sent, in the
                  form of a `tools` entry, without `cache_control`. Send it back unchanged
                  with the block.

                  - `type: "tool_definition"`

                    default: tool_definition

                  - `definition: BetaResponseToolUnion`

                    - `BetaResponseTool object`

                      A custom tool definition, as sent.

                      - `type: optional "custom" or null`

                      - `input_schema: BetaResponseToolInputSchema`

                        [JSON schema](https://json-schema.org/draft/2020-12) for this tool's input.

                        This defines the shape of the `input` that your tool accepts and that the model will produce.

                        - `type: "object"`

                        - `properties: optional map[unknown] or null`

                        - `required: optional array of string or null`

                      - `name: string`

                        Name of the tool.

                        This is how the tool will be called by the model and in `tool_use` blocks.

                        minLength: 1, maxLength: 128, pattern: ^[a-zA-Z0-9_-]{1,128}$

                      - `allowed_callers: optional array of "direct" or "code_execution_20250825" or "code_execution_20260120" or "code_execution_20260521"`

                        - `"direct"`

                        - `"code_execution_20250825"`

                        - `"code_execution_20260120"`

                        - `"code_execution_20260521"`

                      - `defer_loading: optional boolean`

                        If true, tool will not be included in initial system prompt. Only loaded when returned via tool_reference from tool search.

                      - `description: optional string`

                        Description of what this tool does.

                        Tool descriptions should be as detailed as possible. The more information that the model has about what the tool is and how to use it, the better it will perform. You can use natural language descriptions to reinforce important aspects of the tool input JSON schema.

                      - `eager_input_streaming: optional boolean or null`

                        Enable eager input streaming for this tool. When true, tool input parameters will be streamed incrementally as they are generated, and types will be inferred on-the-fly rather than buffering the full JSON output. When false, streaming is disabled for this tool even if the fine-grained-tool-streaming beta is active. When null (default), uses the default behavior based on beta headers.

                      - `input_examples: optional array of map[unknown]`

                      - `strict: optional boolean`

                        When true, guarantees schema validation on tool names and inputs

                    - `BetaToolBash20241022 object`

                      - `type: "bash_20241022"`

                      - `name: "bash"`

                        Name of the tool.

                        This is how the tool will be called by the model and in `tool_use` blocks.

                      - `allowed_callers: optional array of "direct" or "code_execution_20250825" or "code_execution_20260120" or "code_execution_20260521"`

                        - `"direct"`

                        - `"code_execution_20250825"`

                        - `"code_execution_20260120"`

                        - `"code_execution_20260521"`

                      - `cache_control: optional BetaCacheControlEphemeral or null`

                        Create a cache control breakpoint at this content block.

                        - `type: "ephemeral"`

                        - `ttl: optional "5m" or "1h"`

                          The time-to-live for the cache control breakpoint.

                          This may be one the following values:

                          - `5m`: 5 minutes
                          - `1h`: 1 hour

                          Defaults to `5m`. See [prompt caching pricing](https://platform.claude.com/docs/en/build-with-claude/prompt-caching?sdk=http) for details.

                          - `"5m"`

                          - `"1h"`

                      - `defer_loading: optional boolean`

                        If true, tool will not be included in initial system prompt. Only loaded when returned via tool_reference from tool search.

                      - `input_examples: optional array of map[unknown]`

                      - `strict: optional boolean`

                        When true, guarantees schema validation on tool names and inputs

                    - `BetaToolBash20250124 object`

                      - `type: "bash_20250124"`

                      - `name: "bash"`

                        Name of the tool.

                        This is how the tool will be called by the model and in `tool_use` blocks.

                      - `allowed_callers: optional array of "direct" or "code_execution_20250825" or "code_execution_20260120" or "code_execution_20260521"`

                        - `"direct"`

                        - `"code_execution_20250825"`

                        - `"code_execution_20260120"`

                        - `"code_execution_20260521"`

                      - `cache_control: optional BetaCacheControlEphemeral or null`

                        Create a cache control breakpoint at this content block.

                      - `defer_loading: optional boolean`

                        If true, tool will not be included in initial system prompt. Only loaded when returned via tool_reference from tool search.

                      - `input_examples: optional array of map[unknown]`

                      - `strict: optional boolean`

                        When true, guarantees schema validation on tool names and inputs

                    - `BetaCodeExecutionTool20250522 object`

                      - `type: "code_execution_20250522"`

                      - `name: "code_execution"`

                        Name of the tool.

                        This is how the tool will be called by the model and in `tool_use` blocks.

                      - `allowed_callers: optional array of "direct" or "code_execution_20250825" or "code_execution_20260120" or "code_execution_20260521"`

                        - `"direct"`

                        - `"code_execution_20250825"`

                        - `"code_execution_20260120"`

                        - `"code_execution_20260521"`

                      - `cache_control: optional BetaCacheControlEphemeral or null`

                        Create a cache control breakpoint at this content block.

                      - `defer_loading: optional boolean`

                        If true, tool will not be included in initial system prompt. Only loaded when returned via tool_reference from tool search.

                      - `strict: optional boolean`

                        When true, guarantees schema validation on tool names and inputs

                    - `BetaCodeExecutionTool20250825 object`

                      - `type: "code_execution_20250825"`

                      - `name: "code_execution"`

                        Name of the tool.

                        This is how the tool will be called by the model and in `tool_use` blocks.

                      - `allowed_callers: optional array of "direct" or "code_execution_20250825" or "code_execution_20260120" or "code_execution_20260521"`

                        - `"direct"`

                        - `"code_execution_20250825"`

                        - `"code_execution_20260120"`

                        - `"code_execution_20260521"`

                      - `cache_control: optional BetaCacheControlEphemeral or null`

                        Create a cache control breakpoint at this content block.

                      - `defer_loading: optional boolean`

                        If true, tool will not be included in initial system prompt. Only loaded when returned via tool_reference from tool search.

                      - `strict: optional boolean`

                        When true, guarantees schema validation on tool names and inputs

                    - `BetaCodeExecutionTool20260120 object`

                      A `tools` entry for the code execution tool, version `code_execution_20260120`. It adds REPL state persistence to version `code_execution_20250825`.

                      REPL state persistence applies with programmatic tool calling. With it, the Python interpreter state, such as variable bindings, persists across requests that reuse the container.

                      See the [code execution tool guide](https://platform.claude.com/docs/en/agents-and-tools/tool-use/code-execution-tool?sdk=http#tool-versions) to learn what each tool version adds.

                      - `type: "code_execution_20260120"`

                      - `name: "code_execution"`

                        Name of the tool.

                        This is how the tool will be called by the model and in `tool_use` blocks.

                      - `allowed_callers: optional array of "direct" or "code_execution_20250825" or "code_execution_20260120" or "code_execution_20260521"`

                        - `"direct"`

                        - `"code_execution_20250825"`

                        - `"code_execution_20260120"`

                        - `"code_execution_20260521"`

                      - `cache_control: optional BetaCacheControlEphemeral or null`

                        Create a cache control breakpoint at this content block.

                      - `defer_loading: optional boolean`

                        If true, tool will not be included in initial system prompt. Only loaded when returned via tool_reference from tool search.

                      - `strict: optional boolean`

                        When true, guarantees schema validation on tool names and inputs

                    - `BetaCodeExecutionTool20260521 object`

                      Code execution tool with REPL state persistence.

                      - `type: "code_execution_20260521"`

                      - `name: "code_execution"`

                        Name of the tool.

                        This is how the tool will be called by the model and in `tool_use` blocks.

                      - `allowed_callers: optional array of "direct" or "code_execution_20250825" or "code_execution_20260120" or "code_execution_20260521"`

                        - `"direct"`

                        - `"code_execution_20250825"`

                        - `"code_execution_20260120"`

                        - `"code_execution_20260521"`

                      - `cache_control: optional BetaCacheControlEphemeral or null`

                        Create a cache control breakpoint at this content block.

                      - `defer_loading: optional boolean`

                        If true, tool will not be included in initial system prompt. Only loaded when returned via tool_reference from tool search.

                      - `strict: optional boolean`

                        When true, guarantees schema validation on tool names and inputs

                    - `BetaBrowserToolset20260801 object`

                      The browser toolset: a single `tools[]` entry (carrying no
                      `name`) that declares the browser tool family. The model is served
                      the family's tool with any members disabled via `configs` removed
                      from its schema.

                      - `type: "browser_toolset_20260801"`

                      - `cache_control: optional BetaCacheControlEphemeral or null`

                        Create a cache control breakpoint at this content block.

                      - `configs: optional BetaBrowserToolsetConfigs or null`

                        Sparse per-member overrides, keyed by member name. Absent, null, and {} are equivalent; a member's defaults apply wherever its key is absent.

                        - `type: optional BetaBrowserTypeConfig or null`

                          `type`'s config overrides.

                          - `defer_loading: optional boolean or null`

                            Defer loading for this member. Must resolve to the same value on every enabled member of the toolset.

                          - `enabled: optional boolean or null`

                            Whether this member is offered to the model. Default is per member, per the toolset's documentation. A member whose enabled resolves false is withheld from the served schema.

                        - `close_tab: optional BetaBrowserCloseTabConfig or null`

                          `close_tab`'s config overrides.

                          - `defer_loading: optional boolean or null`

                            Defer loading for this member. Must resolve to the same value on every enabled member of the toolset.

                          - `enabled: optional boolean or null`

                            Whether this member is offered to the model. Default is per member, per the toolset's documentation. A member whose enabled resolves false is withheld from the served schema.

                        - `double_click: optional BetaBrowserDoubleClickConfig or null`

                          `double_click`'s config overrides.

                          - `defer_loading: optional boolean or null`

                            Defer loading for this member. Must resolve to the same value on every enabled member of the toolset.

                          - `enabled: optional boolean or null`

                            Whether this member is offered to the model. Default is per member, per the toolset's documentation. A member whose enabled resolves false is withheld from the served schema.

                        - `file_upload: optional BetaBrowserFileUploadConfig or null`

                          `file_upload`'s config overrides.

                          - `defer_loading: optional boolean or null`

                            Defer loading for this member. Must resolve to the same value on every enabled member of the toolset.

                          - `enabled: optional boolean or null`

                            Whether this member is offered to the model. Default is per member, per the toolset's documentation. A member whose enabled resolves false is withheld from the served schema.

                        - `find: optional BetaBrowserFindConfig or null`

                          `find`'s config overrides.

                          - `defer_loading: optional boolean or null`

                            Defer loading for this member. Must resolve to the same value on every enabled member of the toolset.

                          - `enabled: optional boolean or null`

                            Whether this member is offered to the model. Default is per member, per the toolset's documentation. A member whose enabled resolves false is withheld from the served schema.

                        - `form_input: optional BetaBrowserFormInputConfig or null`

                          `form_input`'s config overrides.

                          - `defer_loading: optional boolean or null`

                            Defer loading for this member. Must resolve to the same value on every enabled member of the toolset.

                          - `enabled: optional boolean or null`

                            Whether this member is offered to the model. Default is per member, per the toolset's documentation. A member whose enabled resolves false is withheld from the served schema.

                        - `get_page_text: optional BetaBrowserGetPageTextConfig or null`

                          `get_page_text`'s config overrides.

                          - `defer_loading: optional boolean or null`

                            Defer loading for this member. Must resolve to the same value on every enabled member of the toolset.

                          - `enabled: optional boolean or null`

                            Whether this member is offered to the model. Default is per member, per the toolset's documentation. A member whose enabled resolves false is withheld from the served schema.

                        - `hold_key: optional BetaBrowserHoldKeyConfig or null`

                          `hold_key`'s config overrides.

                          - `defer_loading: optional boolean or null`

                            Defer loading for this member. Must resolve to the same value on every enabled member of the toolset.

                          - `enabled: optional boolean or null`

                            Whether this member is offered to the model. Default is per member, per the toolset's documentation. A member whose enabled resolves false is withheld from the served schema.

                        - `hover: optional BetaBrowserHoverConfig or null`

                          `hover`'s config overrides.

                          - `defer_loading: optional boolean or null`

                            Defer loading for this member. Must resolve to the same value on every enabled member of the toolset.

                          - `enabled: optional boolean or null`

                            Whether this member is offered to the model. Default is per member, per the toolset's documentation. A member whose enabled resolves false is withheld from the served schema.

                        - `javascript_exec: optional BetaBrowserJavaScriptExecConfig or null`

                          `javascript_exec`'s config overrides.

                          - `defer_loading: optional boolean or null`

                            Defer loading for this member. Must resolve to the same value on every enabled member of the toolset.

                          - `enabled: optional boolean or null`

                            Whether this member is offered to the model. Default is per member, per the toolset's documentation. A member whose enabled resolves false is withheld from the served schema.

                        - `key: optional BetaBrowserKeyConfig or null`

                          `key`'s config overrides.

                          - `defer_loading: optional boolean or null`

                            Defer loading for this member. Must resolve to the same value on every enabled member of the toolset.

                          - `enabled: optional boolean or null`

                            Whether this member is offered to the model. Default is per member, per the toolset's documentation. A member whose enabled resolves false is withheld from the served schema.

                        - `left_click: optional BetaBrowserLeftClickConfig or null`

                          `left_click`'s config overrides.

                          - `defer_loading: optional boolean or null`

                            Defer loading for this member. Must resolve to the same value on every enabled member of the toolset.

                          - `enabled: optional boolean or null`

                            Whether this member is offered to the model. Default is per member, per the toolset's documentation. A member whose enabled resolves false is withheld from the served schema.

                        - `left_click_drag: optional BetaBrowserLeftClickDragConfig or null`

                          `left_click_drag`'s config overrides.

                          - `defer_loading: optional boolean or null`

                            Defer loading for this member. Must resolve to the same value on every enabled member of the toolset.

                          - `enabled: optional boolean or null`

                            Whether this member is offered to the model. Default is per member, per the toolset's documentation. A member whose enabled resolves false is withheld from the served schema.

                        - `left_mouse_down: optional BetaBrowserLeftMouseDownConfig or null`

                          `left_mouse_down`'s config overrides.

                          - `defer_loading: optional boolean or null`

                            Defer loading for this member. Must resolve to the same value on every enabled member of the toolset.

                          - `enabled: optional boolean or null`

                            Whether this member is offered to the model. Default is per member, per the toolset's documentation. A member whose enabled resolves false is withheld from the served schema.

                        - `left_mouse_up: optional BetaBrowserLeftMouseUpConfig or null`

                          `left_mouse_up`'s config overrides.

                          - `defer_loading: optional boolean or null`

                            Defer loading for this member. Must resolve to the same value on every enabled member of the toolset.

                          - `enabled: optional boolean or null`

                            Whether this member is offered to the model. Default is per member, per the toolset's documentation. A member whose enabled resolves false is withheld from the served schema.

                        - `list_tabs: optional BetaBrowserListTabsConfig or null`

                          `list_tabs`'s config overrides.

                          - `defer_loading: optional boolean or null`

                            Defer loading for this member. Must resolve to the same value on every enabled member of the toolset.

                          - `enabled: optional boolean or null`

                            Whether this member is offered to the model. Default is per member, per the toolset's documentation. A member whose enabled resolves false is withheld from the served schema.

                        - `middle_click: optional BetaBrowserMiddleClickConfig or null`

                          `middle_click`'s config overrides.

                          - `defer_loading: optional boolean or null`

                            Defer loading for this member. Must resolve to the same value on every enabled member of the toolset.

                          - `enabled: optional boolean or null`

                            Whether this member is offered to the model. Default is per member, per the toolset's documentation. A member whose enabled resolves false is withheld from the served schema.

                        - `mouse_move: optional BetaBrowserMouseMoveConfig or null`

                          `mouse_move`'s config overrides.

                          - `defer_loading: optional boolean or null`

                            Defer loading for this member. Must resolve to the same value on every enabled member of the toolset.

                          - `enabled: optional boolean or null`

                            Whether this member is offered to the model. Default is per member, per the toolset's documentation. A member whose enabled resolves false is withheld from the served schema.

                        - `navigate: optional BetaBrowserNavigateConfig or null`

                          `navigate`'s config overrides.

                          - `defer_loading: optional boolean or null`

                            Defer loading for this member. Must resolve to the same value on every enabled member of the toolset.

                          - `enabled: optional boolean or null`

                            Whether this member is offered to the model. Default is per member, per the toolset's documentation. A member whose enabled resolves false is withheld from the served schema.

                        - `new_tab: optional BetaBrowserNewTabConfig or null`

                          `new_tab`'s config overrides.

                          - `defer_loading: optional boolean or null`

                            Defer loading for this member. Must resolve to the same value on every enabled member of the toolset.

                          - `enabled: optional boolean or null`

                            Whether this member is offered to the model. Default is per member, per the toolset's documentation. A member whose enabled resolves false is withheld from the served schema.

                        - `read_console: optional BetaBrowserReadConsoleConfig or null`

                          `read_console`'s config overrides.

                          - `defer_loading: optional boolean or null`

                            Defer loading for this member. Must resolve to the same value on every enabled member of the toolset.

                          - `enabled: optional boolean or null`

                            Whether this member is offered to the model. Default is per member, per the toolset's documentation. A member whose enabled resolves false is withheld from the served schema.

                        - `read_network: optional BetaBrowserReadNetworkConfig or null`

                          `read_network`'s config overrides.

                          - `defer_loading: optional boolean or null`

                            Defer loading for this member. Must resolve to the same value on every enabled member of the toolset.

                          - `enabled: optional boolean or null`

                            Whether this member is offered to the model. Default is per member, per the toolset's documentation. A member whose enabled resolves false is withheld from the served schema.

                        - `read_page: optional BetaBrowserReadPageConfig or null`

                          `read_page`'s config overrides.

                          - `defer_loading: optional boolean or null`

                            Defer loading for this member. Must resolve to the same value on every enabled member of the toolset.

                          - `enabled: optional boolean or null`

                            Whether this member is offered to the model. Default is per member, per the toolset's documentation. A member whose enabled resolves false is withheld from the served schema.

                        - `right_click: optional BetaBrowserRightClickConfig or null`

                          `right_click`'s config overrides.

                          - `defer_loading: optional boolean or null`

                            Defer loading for this member. Must resolve to the same value on every enabled member of the toolset.

                          - `enabled: optional boolean or null`

                            Whether this member is offered to the model. Default is per member, per the toolset's documentation. A member whose enabled resolves false is withheld from the served schema.

                        - `screenshot: optional BetaBrowserScreenshotConfig or null`

                          `screenshot`'s config overrides.

                          - `defer_loading: optional boolean or null`

                            Defer loading for this member. Must resolve to the same value on every enabled member of the toolset.

                          - `enabled: optional boolean or null`

                            Whether this member is offered to the model. Default is per member, per the toolset's documentation. A member whose enabled resolves false is withheld from the served schema.

                        - `scroll: optional BetaBrowserScrollConfig or null`

                          `scroll`'s config overrides.

                          - `defer_loading: optional boolean or null`

                            Defer loading for this member. Must resolve to the same value on every enabled member of the toolset.

                          - `enabled: optional boolean or null`

                            Whether this member is offered to the model. Default is per member, per the toolset's documentation. A member whose enabled resolves false is withheld from the served schema.

                        - `scroll_to: optional BetaBrowserScrollToConfig or null`

                          `scroll_to`'s config overrides.

                          - `defer_loading: optional boolean or null`

                            Defer loading for this member. Must resolve to the same value on every enabled member of the toolset.

                          - `enabled: optional boolean or null`

                            Whether this member is offered to the model. Default is per member, per the toolset's documentation. A member whose enabled resolves false is withheld from the served schema.

                        - `switch_tab: optional BetaBrowserSwitchTabConfig or null`

                          `switch_tab`'s config overrides.

                          - `defer_loading: optional boolean or null`

                            Defer loading for this member. Must resolve to the same value on every enabled member of the toolset.

                          - `enabled: optional boolean or null`

                            Whether this member is offered to the model. Default is per member, per the toolset's documentation. A member whose enabled resolves false is withheld from the served schema.

                        - `triple_click: optional BetaBrowserTripleClickConfig or null`

                          `triple_click`'s config overrides.

                          - `defer_loading: optional boolean or null`

                            Defer loading for this member. Must resolve to the same value on every enabled member of the toolset.

                          - `enabled: optional boolean or null`

                            Whether this member is offered to the model. Default is per member, per the toolset's documentation. A member whose enabled resolves false is withheld from the served schema.

                        - `wait: optional BetaBrowserWaitConfig or null`

                          `wait`'s config overrides.

                          - `defer_loading: optional boolean or null`

                            Defer loading for this member. Must resolve to the same value on every enabled member of the toolset.

                          - `enabled: optional boolean or null`

                            Whether this member is offered to the model. Default is per member, per the toolset's documentation. A member whose enabled resolves false is withheld from the served schema.

                        - `zoom: optional BetaBrowserZoomConfig or null`

                          `zoom`'s config overrides.

                          - `defer_loading: optional boolean or null`

                            Defer loading for this member. Must resolve to the same value on every enabled member of the toolset.

                          - `enabled: optional boolean or null`

                            Whether this member is offered to the model. Default is per member, per the toolset's documentation. A member whose enabled resolves false is withheld from the served schema.

                    - `BetaToolComputerUse20241022 object`

                      - `type: "computer_20241022"`

                      - `display_height_px: number`

                        The height of the display in pixels.

                        minimum: 1

                      - `display_width_px: number`

                        The width of the display in pixels.

                        minimum: 1

                      - `name: "computer"`

                        Name of the tool.

                        This is how the tool will be called by the model and in `tool_use` blocks.

                      - `allowed_callers: optional array of "direct" or "code_execution_20250825" or "code_execution_20260120" or "code_execution_20260521"`

                        - `"direct"`

                        - `"code_execution_20250825"`

                        - `"code_execution_20260120"`

                        - `"code_execution_20260521"`

                      - `cache_control: optional BetaCacheControlEphemeral or null`

                        Create a cache control breakpoint at this content block.

                      - `defer_loading: optional boolean`

                        If true, tool will not be included in initial system prompt. Only loaded when returned via tool_reference from tool search.

                      - `display_number: optional number or null`

                        The X11 display number (e.g. 0, 1) for the display.

                        minimum: 0

                      - `input_examples: optional array of map[unknown]`

                      - `strict: optional boolean`

                        When true, guarantees schema validation on tool names and inputs

                    - `BetaMemoryTool20250818 object`

                      - `type: "memory_20250818"`

                      - `name: "memory"`

                        Name of the tool.

                        This is how the tool will be called by the model and in `tool_use` blocks.

                      - `allowed_callers: optional array of "direct" or "code_execution_20250825" or "code_execution_20260120" or "code_execution_20260521"`

                        - `"direct"`

                        - `"code_execution_20250825"`

                        - `"code_execution_20260120"`

                        - `"code_execution_20260521"`

                      - `cache_control: optional BetaCacheControlEphemeral or null`

                        Create a cache control breakpoint at this content block.

                      - `defer_loading: optional boolean`

                        If true, tool will not be included in initial system prompt. Only loaded when returned via tool_reference from tool search.

                      - `input_examples: optional array of map[unknown]`

                      - `strict: optional boolean`

                        When true, guarantees schema validation on tool names and inputs

                    - `BetaToolComputerUse20250124 object`

                      - `type: "computer_20250124"`

                      - `display_height_px: number`

                        The height of the display in pixels.

                        minimum: 1

                      - `display_width_px: number`

                        The width of the display in pixels.

                        minimum: 1

                      - `name: "computer"`

                        Name of the tool.

                        This is how the tool will be called by the model and in `tool_use` blocks.

                      - `allowed_callers: optional array of "direct" or "code_execution_20250825" or "code_execution_20260120" or "code_execution_20260521"`

                        - `"direct"`

                        - `"code_execution_20250825"`

                        - `"code_execution_20260120"`

                        - `"code_execution_20260521"`

                      - `cache_control: optional BetaCacheControlEphemeral or null`

                        Create a cache control breakpoint at this content block.

                      - `defer_loading: optional boolean`

                        If true, tool will not be included in initial system prompt. Only loaded when returned via tool_reference from tool search.

                      - `display_number: optional number or null`

                        The X11 display number (e.g. 0, 1) for the display.

                        minimum: 0

                      - `input_examples: optional array of map[unknown]`

                      - `strict: optional boolean`

                        When true, guarantees schema validation on tool names and inputs

                    - `BetaToolTextEditor20241022 object`

                      - `type: "text_editor_20241022"`

                      - `name: "str_replace_editor"`

                        Name of the tool.

                        This is how the tool will be called by the model and in `tool_use` blocks.

                      - `allowed_callers: optional array of "direct" or "code_execution_20250825" or "code_execution_20260120" or "code_execution_20260521"`

                        - `"direct"`

                        - `"code_execution_20250825"`

                        - `"code_execution_20260120"`

                        - `"code_execution_20260521"`

                      - `cache_control: optional BetaCacheControlEphemeral or null`

                        Create a cache control breakpoint at this content block.

                      - `defer_loading: optional boolean`

                        If true, tool will not be included in initial system prompt. Only loaded when returned via tool_reference from tool search.

                      - `input_examples: optional array of map[unknown]`

                      - `strict: optional boolean`

                        When true, guarantees schema validation on tool names and inputs

                    - `BetaToolComputerUse20251124 object`

                      - `type: "computer_20251124"`

                      - `display_height_px: number`

                        The height of the display in pixels.

                        minimum: 1

                      - `display_width_px: number`

                        The width of the display in pixels.

                        minimum: 1

                      - `name: "computer"`

                        Name of the tool.

                        This is how the tool will be called by the model and in `tool_use` blocks.

                      - `allowed_callers: optional array of "direct" or "code_execution_20250825" or "code_execution_20260120" or "code_execution_20260521"`

                        - `"direct"`

                        - `"code_execution_20250825"`

                        - `"code_execution_20260120"`

                        - `"code_execution_20260521"`

                      - `cache_control: optional BetaCacheControlEphemeral or null`

                        Create a cache control breakpoint at this content block.

                      - `defer_loading: optional boolean`

                        If true, tool will not be included in initial system prompt. Only loaded when returned via tool_reference from tool search.

                      - `display_number: optional number or null`

                        The X11 display number (e.g. 0, 1) for the display.

                        minimum: 0

                      - `enable_zoom: optional boolean`

                        Whether to enable an action to take a zoomed-in screenshot of the screen.

                      - `input_examples: optional array of map[unknown]`

                      - `strict: optional boolean`

                        When true, guarantees schema validation on tool names and inputs

                    - `BetaComputerToolset20260801 object`

                      The computer toolset: a single `tools[]` entry (carrying no
                      `name`) that declares the computer tool family. The model is
                      served the family's tool with any members disabled via `configs`
                      removed from its schema. Every member is enabled by default, zoom
                      included. The single-tool options `display_number` and
                      `enable_zoom` are not fields of a toolset entry — it carries only
                      `type`, `configs`, and `cache_control`; zoom is controlled
                      via `configs.zoom.enabled`.

                      - `type: "computer_toolset_20260801"`

                      - `cache_control: optional BetaCacheControlEphemeral or null`

                        Create a cache control breakpoint at this content block.

                      - `configs: optional BetaComputerToolsetConfigs or null`

                        Sparse per-member overrides, keyed by member name. Absent, null, and {} are equivalent; a member's defaults apply wherever its key is absent.

                        - `type: optional BetaComputerTypeConfig or null`

                          `type`'s config overrides.

                          - `defer_loading: optional boolean or null`

                            Defer loading for this member. Must resolve to the same value on every enabled member of the toolset.

                          - `enabled: optional boolean or null`

                            Whether this member is offered to the model. Default is per member, per the toolset's documentation. A member whose enabled resolves false is withheld from the served schema.

                        - `cursor_position: optional BetaComputerCursorPositionConfig or null`

                          `cursor_position`'s config overrides.

                          - `defer_loading: optional boolean or null`

                            Defer loading for this member. Must resolve to the same value on every enabled member of the toolset.

                          - `enabled: optional boolean or null`

                            Whether this member is offered to the model. Default is per member, per the toolset's documentation. A member whose enabled resolves false is withheld from the served schema.

                        - `double_click: optional BetaComputerDoubleClickConfig or null`

                          `double_click`'s config overrides.

                          - `defer_loading: optional boolean or null`

                            Defer loading for this member. Must resolve to the same value on every enabled member of the toolset.

                          - `enabled: optional boolean or null`

                            Whether this member is offered to the model. Default is per member, per the toolset's documentation. A member whose enabled resolves false is withheld from the served schema.

                        - `hold_key: optional BetaComputerHoldKeyConfig or null`

                          `hold_key`'s config overrides.

                          - `defer_loading: optional boolean or null`

                            Defer loading for this member. Must resolve to the same value on every enabled member of the toolset.

                          - `enabled: optional boolean or null`

                            Whether this member is offered to the model. Default is per member, per the toolset's documentation. A member whose enabled resolves false is withheld from the served schema.

                        - `key: optional BetaComputerKeyConfig or null`

                          `key`'s config overrides.

                          - `defer_loading: optional boolean or null`

                            Defer loading for this member. Must resolve to the same value on every enabled member of the toolset.

                          - `enabled: optional boolean or null`

                            Whether this member is offered to the model. Default is per member, per the toolset's documentation. A member whose enabled resolves false is withheld from the served schema.

                        - `left_click: optional BetaComputerLeftClickConfig or null`

                          `left_click`'s config overrides.

                          - `defer_loading: optional boolean or null`

                            Defer loading for this member. Must resolve to the same value on every enabled member of the toolset.

                          - `enabled: optional boolean or null`

                            Whether this member is offered to the model. Default is per member, per the toolset's documentation. A member whose enabled resolves false is withheld from the served schema.

                        - `left_click_drag: optional BetaComputerLeftClickDragConfig or null`

                          `left_click_drag`'s config overrides.

                          - `defer_loading: optional boolean or null`

                            Defer loading for this member. Must resolve to the same value on every enabled member of the toolset.

                          - `enabled: optional boolean or null`

                            Whether this member is offered to the model. Default is per member, per the toolset's documentation. A member whose enabled resolves false is withheld from the served schema.

                        - `left_mouse_down: optional BetaComputerLeftMouseDownConfig or null`

                          `left_mouse_down`'s config overrides.

                          - `defer_loading: optional boolean or null`

                            Defer loading for this member. Must resolve to the same value on every enabled member of the toolset.

                          - `enabled: optional boolean or null`

                            Whether this member is offered to the model. Default is per member, per the toolset's documentation. A member whose enabled resolves false is withheld from the served schema.

                        - `left_mouse_up: optional BetaComputerLeftMouseUpConfig or null`

                          `left_mouse_up`'s config overrides.

                          - `defer_loading: optional boolean or null`

                            Defer loading for this member. Must resolve to the same value on every enabled member of the toolset.

                          - `enabled: optional boolean or null`

                            Whether this member is offered to the model. Default is per member, per the toolset's documentation. A member whose enabled resolves false is withheld from the served schema.

                        - `middle_click: optional BetaComputerMiddleClickConfig or null`

                          `middle_click`'s config overrides.

                          - `defer_loading: optional boolean or null`

                            Defer loading for this member. Must resolve to the same value on every enabled member of the toolset.

                          - `enabled: optional boolean or null`

                            Whether this member is offered to the model. Default is per member, per the toolset's documentation. A member whose enabled resolves false is withheld from the served schema.

                        - `mouse_move: optional BetaComputerMouseMoveConfig or null`

                          `mouse_move`'s config overrides.

                          - `defer_loading: optional boolean or null`

                            Defer loading for this member. Must resolve to the same value on every enabled member of the toolset.

                          - `enabled: optional boolean or null`

                            Whether this member is offered to the model. Default is per member, per the toolset's documentation. A member whose enabled resolves false is withheld from the served schema.

                        - `right_click: optional BetaComputerRightClickConfig or null`

                          `right_click`'s config overrides.

                          - `defer_loading: optional boolean or null`

                            Defer loading for this member. Must resolve to the same value on every enabled member of the toolset.

                          - `enabled: optional boolean or null`

                            Whether this member is offered to the model. Default is per member, per the toolset's documentation. A member whose enabled resolves false is withheld from the served schema.

                        - `screenshot: optional BetaComputerScreenshotConfig or null`

                          `screenshot`'s config overrides.

                          - `defer_loading: optional boolean or null`

                            Defer loading for this member. Must resolve to the same value on every enabled member of the toolset.

                          - `enabled: optional boolean or null`

                            Whether this member is offered to the model. Default is per member, per the toolset's documentation. A member whose enabled resolves false is withheld from the served schema.

                        - `scroll: optional BetaComputerScrollConfig or null`

                          `scroll`'s config overrides.

                          - `defer_loading: optional boolean or null`

                            Defer loading for this member. Must resolve to the same value on every enabled member of the toolset.

                          - `enabled: optional boolean or null`

                            Whether this member is offered to the model. Default is per member, per the toolset's documentation. A member whose enabled resolves false is withheld from the served schema.

                        - `triple_click: optional BetaComputerTripleClickConfig or null`

                          `triple_click`'s config overrides.

                          - `defer_loading: optional boolean or null`

                            Defer loading for this member. Must resolve to the same value on every enabled member of the toolset.

                          - `enabled: optional boolean or null`

                            Whether this member is offered to the model. Default is per member, per the toolset's documentation. A member whose enabled resolves false is withheld from the served schema.

                        - `wait: optional BetaComputerWaitConfig or null`

                          `wait`'s config overrides.

                          - `defer_loading: optional boolean or null`

                            Defer loading for this member. Must resolve to the same value on every enabled member of the toolset.

                          - `enabled: optional boolean or null`

                            Whether this member is offered to the model. Default is per member, per the toolset's documentation. A member whose enabled resolves false is withheld from the served schema.

                        - `zoom: optional BetaComputerZoomConfig or null`

                          `zoom`'s config overrides.

                          - `defer_loading: optional boolean or null`

                            Defer loading for this member. Must resolve to the same value on every enabled member of the toolset.

                          - `enabled: optional boolean or null`

                            Whether this member is offered to the model. Default is per member, per the toolset's documentation. A member whose enabled resolves false is withheld from the served schema.

                    - `BetaToolTextEditor20250124 object`

                      - `type: "text_editor_20250124"`

                      - `name: "str_replace_editor"`

                        Name of the tool.

                        This is how the tool will be called by the model and in `tool_use` blocks.

                      - `allowed_callers: optional array of "direct" or "code_execution_20250825" or "code_execution_20260120" or "code_execution_20260521"`

                        - `"direct"`

                        - `"code_execution_20250825"`

                        - `"code_execution_20260120"`

                        - `"code_execution_20260521"`

                      - `cache_control: optional BetaCacheControlEphemeral or null`

                        Create a cache control breakpoint at this content block.

                      - `defer_loading: optional boolean`

                        If true, tool will not be included in initial system prompt. Only loaded when returned via tool_reference from tool search.

                      - `input_examples: optional array of map[unknown]`

                      - `strict: optional boolean`

                        When true, guarantees schema validation on tool names and inputs

                    - `BetaToolTextEditor20250429 object`

                      - `type: "text_editor_20250429"`

                      - `name: "str_replace_based_edit_tool"`

                        Name of the tool.

                        This is how the tool will be called by the model and in `tool_use` blocks.

                      - `allowed_callers: optional array of "direct" or "code_execution_20250825" or "code_execution_20260120" or "code_execution_20260521"`

                        - `"direct"`

                        - `"code_execution_20250825"`

                        - `"code_execution_20260120"`

                        - `"code_execution_20260521"`

                      - `cache_control: optional BetaCacheControlEphemeral or null`

                        Create a cache control breakpoint at this content block.

                      - `defer_loading: optional boolean`

                        If true, tool will not be included in initial system prompt. Only loaded when returned via tool_reference from tool search.

                      - `input_examples: optional array of map[unknown]`

                      - `strict: optional boolean`

                        When true, guarantees schema validation on tool names and inputs

                    - `BetaToolTextEditor20250728 object`

                      - `type: "text_editor_20250728"`

                      - `name: "str_replace_based_edit_tool"`

                        Name of the tool.

                        This is how the tool will be called by the model and in `tool_use` blocks.

                      - `allowed_callers: optional array of "direct" or "code_execution_20250825" or "code_execution_20260120" or "code_execution_20260521"`

                        - `"direct"`

                        - `"code_execution_20250825"`

                        - `"code_execution_20260120"`

                        - `"code_execution_20260521"`

                      - `cache_control: optional BetaCacheControlEphemeral or null`

                        Create a cache control breakpoint at this content block.

                      - `defer_loading: optional boolean`

                        If true, tool will not be included in initial system prompt. Only loaded when returned via tool_reference from tool search.

                      - `input_examples: optional array of map[unknown]`

                      - `max_characters: optional number or null`

                        Maximum number of characters to display when viewing a file. If not specified, defaults to displaying the full file.

                        minimum: 1

                      - `strict: optional boolean`

                        When true, guarantees schema validation on tool names and inputs

                    - `BetaWebSearchTool20250305 object`

                      - `type: "web_search_20250305"`

                      - `name: "web_search"`

                        Name of the tool.

                        This is how the tool will be called by the model and in `tool_use` blocks.

                      - `allowed_callers: optional array of "direct" or "code_execution_20250825" or "code_execution_20260120" or "code_execution_20260521"`

                        - `"direct"`

                        - `"code_execution_20250825"`

                        - `"code_execution_20260120"`

                        - `"code_execution_20260521"`

                      - `allowed_domains: optional array of string or null`

                        If provided, only these domains will be included in results. Cannot be used alongside `blocked_domains`.

                      - `blocked_domains: optional array of string or null`

                        If provided, these domains will never appear in results. Cannot be used alongside `allowed_domains`.

                      - `cache_control: optional BetaCacheControlEphemeral or null`

                        Create a cache control breakpoint at this content block.

                      - `defer_loading: optional boolean`

                        If true, tool will not be included in initial system prompt. Only loaded when returned via tool_reference from tool search.

                      - `max_uses: optional number or null`

                        Maximum number of times the tool can be used in the API request.

                        minimum: 1

                      - `strict: optional boolean`

                        When true, guarantees schema validation on tool names and inputs

                      - `user_location: optional BetaUserLocation or null`

                        Parameters for the user's location. Used to provide more relevant search results.

                        - `type: "approximate"`

                        - `city: optional string or null`

                          The city of the user.

                          minLength: 1, maxLength: 255

                        - `country: optional string or null`

                          The two letter [ISO country code](https://en.wikipedia.org/wiki/ISO_3166-1_alpha-2) of the user.

                          minLength: 2, maxLength: 2

                        - `region: optional string or null`

                          The region of the user.

                          minLength: 1, maxLength: 255

                        - `timezone: optional string or null`

                          The [IANA timezone](https://nodatime.org/TimeZones) of the user.

                          minLength: 1, maxLength: 255

                    - `BetaWebFetchTool20250910 object`

                      - `type: "web_fetch_20250910"`

                      - `name: "web_fetch"`

                        Name of the tool.

                        This is how the tool will be called by the model and in `tool_use` blocks.

                      - `allowed_callers: optional array of "direct" or "code_execution_20250825" or "code_execution_20260120" or "code_execution_20260521"`

                        - `"direct"`

                        - `"code_execution_20250825"`

                        - `"code_execution_20260120"`

                        - `"code_execution_20260521"`

                      - `allowed_domains: optional array of string or null`

                        List of domains to allow fetching from

                      - `blocked_domains: optional array of string or null`

                        List of domains to block fetching from

                      - `cache_control: optional BetaCacheControlEphemeral or null`

                        Create a cache control breakpoint at this content block.

                      - `citations: optional BetaCitationsConfigParam or null`

                        Citations configuration for fetched documents. Citations are disabled by default.

                        - `enabled: optional boolean`

                      - `defer_loading: optional boolean`

                        If true, tool will not be included in initial system prompt. Only loaded when returned via tool_reference from tool search.

                      - `max_content_tokens: optional number or null`

                        Maximum number of tokens used by including web page text content in the context. The limit is approximate and does not apply to binary content such as PDFs.

                        minimum: 1

                      - `max_uses: optional number or null`

                        Maximum number of times the tool can be used in the API request.

                        minimum: 1

                      - `strict: optional boolean`

                        When true, guarantees schema validation on tool names and inputs

                      - `url_sources: optional BetaWebFetchURLSources or null`

                        Which sources contribute to the set of URLs the tool may fetch. Omitted means every source.

                        - `client_tool_results: optional BetaWebFetchURLSourceAll or BetaWebFetchURLSourceNone or BetaWebFetchURLSourceOnly or BetaWebFetchURLSourceExcept`

                          Which client tools' results contribute fetchable URLs: "all", "none", or an only or except list of client tool names from tools[].

                          - `BetaWebFetchURLSourceAll object`

                            The `url_sources` variant under which a source contributes in
                            full: every result of the tool filter's source, or all user input.

                            - `type: "all"`

                          - `BetaWebFetchURLSourceNone object`

                            The `url_sources` variant under which a source contributes nothing:
                            no result of the tool filter's source, or no user input.

                            - `type: "none"`

                          - `BetaWebFetchURLSourceOnly object`

                            The tool filter variant under which only the named tools' results
                            contribute.

                            - `type: "only"`

                            - `tools: array of BetaWebFetchURLSourceToolReference`

                              - `type: "tool_reference"`

                              - `name: string`

                          - `BetaWebFetchURLSourceExcept object`

                            The tool filter variant under which every result but the named
                            tools' contributes.

                            - `type: "except"`

                            - `tools: array of BetaWebFetchURLSourceToolReference`

                              - `type: "tool_reference"`

                              - `name: string`

                        - `server_tool_results: optional BetaWebFetchURLSourceAll or BetaWebFetchURLSourceNone or BetaWebFetchURLSourceOnly or BetaWebFetchURLSourceExcept`

                          Which server tools' results contribute fetchable URLs: "all", "none", or an only or except list of server tool names from tools[]; only web_search and web_fetch results ever contribute.

                          - `BetaWebFetchURLSourceAll object`

                            The `url_sources` variant under which a source contributes in
                            full: every result of the tool filter's source, or all user input.

                          - `BetaWebFetchURLSourceNone object`

                            The `url_sources` variant under which a source contributes nothing:
                            no result of the tool filter's source, or no user input.

                          - `BetaWebFetchURLSourceOnly object`

                            The tool filter variant under which only the named tools' results
                            contribute.

                          - `BetaWebFetchURLSourceExcept object`

                            The tool filter variant under which every result but the named
                            tools' contributes.

                        - `user_input: optional BetaWebFetchURLSourceAll or BetaWebFetchURLSourceNone`

                          Whether URLs in user messages are fetchable: "all" or "none".

                          - `BetaWebFetchURLSourceAll object`

                            The `url_sources` variant under which a source contributes in
                            full: every result of the tool filter's source, or all user input.

                          - `BetaWebFetchURLSourceNone object`

                            The `url_sources` variant under which a source contributes nothing:
                            no result of the tool filter's source, or no user input.

                    - `BetaWebSearchTool20260209 object`

                      - `type: "web_search_20260209"`

                      - `name: "web_search"`

                        Name of the tool.

                        This is how the tool will be called by the model and in `tool_use` blocks.

                      - `allowed_callers: optional array of "direct" or "code_execution_20250825" or "code_execution_20260120" or "code_execution_20260521"`

                        - `"direct"`

                        - `"code_execution_20250825"`

                        - `"code_execution_20260120"`

                        - `"code_execution_20260521"`

                      - `allowed_domains: optional array of string or null`

                        If provided, only these domains will be included in results. Cannot be used alongside `blocked_domains`.

                      - `blocked_domains: optional array of string or null`

                        If provided, these domains will never appear in results. Cannot be used alongside `allowed_domains`.

                      - `cache_control: optional BetaCacheControlEphemeral or null`

                        Create a cache control breakpoint at this content block.

                      - `defer_loading: optional boolean`

                        If true, tool will not be included in initial system prompt. Only loaded when returned via tool_reference from tool search.

                      - `max_uses: optional number or null`

                        Maximum number of times the tool can be used in the API request.

                        minimum: 1

                      - `strict: optional boolean`

                        When true, guarantees schema validation on tool names and inputs

                      - `user_location: optional BetaUserLocation or null`

                        Parameters for the user's location. Used to provide more relevant search results.

                    - `BetaWebFetchTool20260209 object`

                      - `type: "web_fetch_20260209"`

                      - `name: "web_fetch"`

                        Name of the tool.

                        This is how the tool will be called by the model and in `tool_use` blocks.

                      - `allowed_callers: optional array of "direct" or "code_execution_20250825" or "code_execution_20260120" or "code_execution_20260521"`

                        - `"direct"`

                        - `"code_execution_20250825"`

                        - `"code_execution_20260120"`

                        - `"code_execution_20260521"`

                      - `allowed_domains: optional array of string or null`

                        List of domains to allow fetching from

                      - `blocked_domains: optional array of string or null`

                        List of domains to block fetching from

                      - `cache_control: optional BetaCacheControlEphemeral or null`

                        Create a cache control breakpoint at this content block.

                      - `citations: optional BetaCitationsConfigParam or null`

                        Citations configuration for fetched documents. Citations are disabled by default.

                      - `defer_loading: optional boolean`

                        If true, tool will not be included in initial system prompt. Only loaded when returned via tool_reference from tool search.

                      - `max_content_tokens: optional number or null`

                        Maximum number of tokens used by including web page text content in the context. The limit is approximate and does not apply to binary content such as PDFs.

                        minimum: 1

                      - `max_uses: optional number or null`

                        Maximum number of times the tool can be used in the API request.

                        minimum: 1

                      - `strict: optional boolean`

                        When true, guarantees schema validation on tool names and inputs

                      - `url_sources: optional BetaWebFetchURLSources or null`

                        Which sources contribute to the set of URLs the tool may fetch. Omitted means every source.

                    - `BetaWebFetchTool20260309 object`

                      Web fetch tool with use_cache parameter for bypassing cached content.

                      - `type: "web_fetch_20260309"`

                      - `name: "web_fetch"`

                        Name of the tool.

                        This is how the tool will be called by the model and in `tool_use` blocks.

                      - `allowed_callers: optional array of "direct" or "code_execution_20250825" or "code_execution_20260120" or "code_execution_20260521"`

                        - `"direct"`

                        - `"code_execution_20250825"`

                        - `"code_execution_20260120"`

                        - `"code_execution_20260521"`

                      - `allowed_domains: optional array of string or null`

                        List of domains to allow fetching from

                      - `blocked_domains: optional array of string or null`

                        List of domains to block fetching from

                      - `cache_control: optional BetaCacheControlEphemeral or null`

                        Create a cache control breakpoint at this content block.

                      - `citations: optional BetaCitationsConfigParam or null`

                        Citations configuration for fetched documents. Citations are disabled by default.

                      - `defer_loading: optional boolean`

                        If true, tool will not be included in initial system prompt. Only loaded when returned via tool_reference from tool search.

                      - `max_content_tokens: optional number or null`

                        Maximum number of tokens used by including web page text content in the context. The limit is approximate and does not apply to binary content such as PDFs.

                        minimum: 1

                      - `max_uses: optional number or null`

                        Maximum number of times the tool can be used in the API request.

                        minimum: 1

                      - `strict: optional boolean`

                        When true, guarantees schema validation on tool names and inputs

                      - `url_sources: optional BetaWebFetchURLSources or null`

                        Which sources contribute to the set of URLs the tool may fetch. Omitted means every source.

                      - `use_cache: optional boolean`

                        Whether to use cached content. Set to false to bypass the cache and fetch fresh content. Only set to false when the user explicitly requests fresh content or when fetching rapidly-changing sources.

                    - `BetaWebSearchTool20260318 object`

                      - `type: "web_search_20260318"`

                      - `name: "web_search"`

                        Name of the tool.

                        This is how the tool will be called by the model and in `tool_use` blocks.

                      - `allowed_callers: optional array of "direct" or "code_execution_20250825" or "code_execution_20260120" or "code_execution_20260521"`

                        - `"direct"`

                        - `"code_execution_20250825"`

                        - `"code_execution_20260120"`

                        - `"code_execution_20260521"`

                      - `allowed_domains: optional array of string or null`

                        If provided, only these domains will be included in results. Cannot be used alongside `blocked_domains`.

                      - `blocked_domains: optional array of string or null`

                        If provided, these domains will never appear in results. Cannot be used alongside `allowed_domains`.

                      - `cache_control: optional BetaCacheControlEphemeral or null`

                        Create a cache control breakpoint at this content block.

                      - `defer_loading: optional boolean`

                        If true, tool will not be included in initial system prompt. Only loaded when returned via tool_reference from tool search.

                      - `max_uses: optional number or null`

                        Maximum number of times the tool can be used in the API request.

                        minimum: 1

                      - `response_inclusion: optional "full" or "excluded"`

                        How this tool's result blocks appear in the API response when the result was consumed by a completed code_execution call in the same turn. 'full' returns the complete content (default). 'excluded' drops the nested server_tool_use and result block pair entirely. Results from direct calls, or from code_execution calls that paused before completing, are always returned in full so they can be sent back on the next turn.

                        - `"full"`

                        - `"excluded"`

                      - `strict: optional boolean`

                        When true, guarantees schema validation on tool names and inputs

                      - `user_location: optional BetaUserLocation or null`

                        Parameters for the user's location. Used to provide more relevant search results.

                    - `BetaWebFetchTool20260318 object`

                      - `type: "web_fetch_20260318"`

                      - `name: "web_fetch"`

                        Name of the tool.

                        This is how the tool will be called by the model and in `tool_use` blocks.

                      - `allowed_callers: optional array of "direct" or "code_execution_20250825" or "code_execution_20260120" or "code_execution_20260521"`

                        - `"direct"`

                        - `"code_execution_20250825"`

                        - `"code_execution_20260120"`

                        - `"code_execution_20260521"`

                      - `allowed_domains: optional array of string or null`

                        List of domains to allow fetching from

                      - `blocked_domains: optional array of string or null`

                        List of domains to block fetching from

                      - `cache_control: optional BetaCacheControlEphemeral or null`

                        Create a cache control breakpoint at this content block.

                      - `citations: optional BetaCitationsConfigParam or null`

                        Citations configuration for fetched documents. Citations are disabled by default.

                      - `defer_loading: optional boolean`

                        If true, tool will not be included in initial system prompt. Only loaded when returned via tool_reference from tool search.

                      - `max_content_tokens: optional number or null`

                        Maximum number of tokens used by including web page text content in the context. The limit is approximate and does not apply to binary content such as PDFs.

                        minimum: 1

                      - `max_uses: optional number or null`

                        Maximum number of times the tool can be used in the API request.

                        minimum: 1

                      - `response_inclusion: optional "full" or "excluded"`

                        How this tool's result blocks appear in the API response when the result was consumed by a completed code_execution call in the same turn. 'full' returns the complete content (default). 'excluded' drops the nested server_tool_use and result block pair entirely. Results from direct calls, or from code_execution calls that paused before completing, are always returned in full so they can be sent back on the next turn.

                        - `"full"`

                        - `"excluded"`

                      - `strict: optional boolean`

                        When true, guarantees schema validation on tool names and inputs

                      - `url_sources: optional BetaWebFetchURLSources or null`

                        Which sources contribute to the set of URLs the tool may fetch. Omitted means every source.

                      - `use_cache: optional boolean`

                        Whether to use cached content. Set to false to bypass the cache and fetch fresh content. Only set to false when the user explicitly requests fresh content or when fetching rapidly-changing sources.

                    - `BetaAdvisorTool20260301 object`

                      - `type: "advisor_20260301"`

                      - `model: Model`

                        The model that will complete your prompt.

                        See [models](https://docs.anthropic.com/en/docs/models-overview) for additional details and options.

                        - `"claude-opus-5-6"`

                          Powerful intelligence for coding, knowledge work, and long-running agents

                        - `"claude-sonnet-5-6"`

                          Efficient model for coding and agents

                        - `"claude-fable-5-2"`

                          Built for the most ambitious work in coding, enterprise workflows, and the sciences

                        - `"claude-mythos-5-2"`

                          Built for the most demanding cybersecurity and life sciences research, available through verification programs

                        - `"claude-haiku-5-5"`

                          Fastest model for high-volume, real-time tasks

                        - `"claude-sonnet-5-5"`

                          Efficient model for coding and agents

                        - `"claude-fable-5-1"`

                          Frontier intelligence for ambitious tasks across coding, scientific discovery, and enterprise workflows

                        - `"claude-opus-5-5"`

                          Powerful intelligence for coding, knowledge work, and long-running agents

                        - `"claude-mythos-5-1"`

                          Our most capable model for cybersecurity and biology research, available through trusted access programs

                        - `"claude-sonnet-5"`

                          Efficient model for coding and agents

                        - `"claude-fable-5"`

                          Next generation of intelligence for the hardest knowledge work and coding problems

                        - `"claude-mythos-5"`

                          Most capable model for cybersecurity and biology research

                        - `"claude-opus-5"`

                          Powerful intelligence for long-running agents and coding

                        - `"claude-opus-4-8"`

                          Powerful intelligence for long-running agents and coding

                        - `"claude-opus-4-7"`

                          Powerful intelligence for long-running agents and coding

                        - `"claude-opus-4-6"`

                          Powerful intelligence for long-running agents and coding

                        - `"claude-sonnet-4-6"`

                          Best combination of speed and intelligence

                        - `"claude-haiku-4-5"`

                        - `"claude-haiku-4-5-20251001"`

                        - `"claude-opus-4-5"`

                          **Deprecated**: Will reach end-of-life on January 22, 2027. Please migrate to claude-opus-5-5. Visit https://docs.anthropic.com/en/docs/resources/model-deprecations for more information.

                          Powerful intelligence for long-running agents and coding

                        - `"claude-opus-4-5-20251101"`

                          **Deprecated**: Will reach end-of-life on January 22, 2027. Please migrate to claude-opus-5-5. Visit https://docs.anthropic.com/en/docs/resources/model-deprecations for more information.

                          Powerful intelligence for long-running agents and coding

                        - `string`

                      - `name: "advisor"`

                        Name of the tool.

                        This is how the tool will be called by the model and in `tool_use` blocks.

                      - `allowed_callers: optional array of "direct" or "code_execution_20250825" or "code_execution_20260120" or "code_execution_20260521"`

                        - `"direct"`

                        - `"code_execution_20250825"`

                        - `"code_execution_20260120"`

                        - `"code_execution_20260521"`

                      - `cache_control: optional BetaCacheControlEphemeral or null`

                        Create a cache control breakpoint at this content block.

                      - `caching: optional BetaCacheControlEphemeral or null`

                        Caching for the advisor's own prompt. When set, each advisor call writes a cache entry at the given TTL so subsequent calls in the same conversation read the stable prefix. When omitted, the advisor prompt is not cached.

                      - `defer_loading: optional boolean`

                        If true, tool will not be included in initial system prompt. Only loaded when returned via tool_reference from tool search.

                      - `max_tokens: optional number or null`

                        Bounds the advisor's total output (thinking + text) per call. When the advisor hits this cap, the returned advisor_result or advisor_redacted_result block carries stop_reason='max_tokens', and a truncation note is appended to the advice text the worker model sees (inside the encrypted blob in redacted mode). When set, the API also passes the advisor its remaining-token budget, so the advisor shapes its output toward the cap. When omitted, the advisor model's default output cap applies and the API doesn't pass a budget.

                        minimum: 1024

                      - `max_uses: optional number or null`

                        Maximum number of times the tool can be used in the API request.

                        minimum: 1

                      - `strict: optional boolean`

                        When true, guarantees schema validation on tool names and inputs

                    - `BetaToolSearchToolBM25_20251119 object`

                      - `type: "tool_search_tool_bm25_20251119" or "tool_search_tool_bm25"`

                        - `"tool_search_tool_bm25_20251119"`

                        - `"tool_search_tool_bm25"`

                      - `name: "tool_search_tool_bm25"`

                        Name of the tool.

                        This is how the tool will be called by the model and in `tool_use` blocks.

                      - `allowed_callers: optional array of "direct" or "code_execution_20250825" or "code_execution_20260120" or "code_execution_20260521"`

                        - `"direct"`

                        - `"code_execution_20250825"`

                        - `"code_execution_20260120"`

                        - `"code_execution_20260521"`

                      - `cache_control: optional BetaCacheControlEphemeral or null`

                        Create a cache control breakpoint at this content block.

                      - `defer_loading: optional boolean`

                        If true, tool will not be included in initial system prompt. Only loaded when returned via tool_reference from tool search.

                      - `strict: optional boolean`

                        When true, guarantees schema validation on tool names and inputs

                    - `BetaToolSearchToolRegex20251119 object`

                      - `type: "tool_search_tool_regex_20251119" or "tool_search_tool_regex"`

                        - `"tool_search_tool_regex_20251119"`

                        - `"tool_search_tool_regex"`

                      - `name: "tool_search_tool_regex"`

                        Name of the tool.

                        This is how the tool will be called by the model and in `tool_use` blocks.

                      - `allowed_callers: optional array of "direct" or "code_execution_20250825" or "code_execution_20260120" or "code_execution_20260521"`

                        - `"direct"`

                        - `"code_execution_20250825"`

                        - `"code_execution_20260120"`

                        - `"code_execution_20260521"`

                      - `cache_control: optional BetaCacheControlEphemeral or null`

                        Create a cache control breakpoint at this content block.

                      - `defer_loading: optional boolean`

                        If true, tool will not be included in initial system prompt. Only loaded when returned via tool_reference from tool search.

                      - `strict: optional boolean`

                        When true, guarantees schema validation on tool names and inputs

                    - `BetaMCPToolset object`

                      Configuration for a group of tools from an MCP server.

                      Allows configuring enabled status and defer_loading for all tools
                      from an MCP server, with optional per-tool overrides.

                      - `type: "mcp_toolset"`

                      - `mcp_server_name: string`

                        Name of the MCP server to configure tools for

                        minLength: 1, maxLength: 255

                      - `cache_control: optional BetaCacheControlEphemeral or null`

                        Create a cache control breakpoint at this content block.

                      - `configs: optional map[BetaMCPToolConfig] or null`

                        Configuration overrides for specific tools, keyed by tool name

                        - `defer_loading: optional boolean`

                        - `enabled: optional boolean`

                      - `default_config: optional BetaMCPToolDefaultConfig`

                        Default configuration applied to all tools from this server

                        - `defer_loading: optional boolean`

                        - `enabled: optional boolean`

                      - `tools: optional array of BetaMCPToolParam or null`

                        The server's tool listing, pinned: when present, the server is not asked for its tools before sampling and exactly these entries, with `default_config` and `configs` applied, are the toolset's tools. Copy it from the `mcp_tool_listing` block of an earlier response.

                        - `input_schema: map[unknown]`

                          The tool's input schema as the MCP server lists it, verbatim.

                        - `name: string`

                          The tool's name as the MCP server lists it (not prefixed with the server name).

                          minLength: 1

                        - `description: optional string or null`

                          The tool's description as the MCP server lists it.

                    - `BetaWaitTool20261101 object`

                      The tool that the model calls when it has nothing to do until a running
                      tool call has a result.

                      Declare it from the first request of a conversation, so that `tools` does not
                      change midway. A request must declare it once `messages` holds a `tool_result`
                      whose `status` is `running`, or a later result for the same call.

                      The API does not wait. After a `wait` call, send your next request when a
                      result is ready, or when any `timeout_seconds` in the `wait` call's input or
                      your `max_wait_seconds` has passed. In that request, answer the `wait` call
                      with a `tool_result` of its own, and send each ready result as a `tool_result`
                      with the `tool_use_id` of the call that it belongs to.

                      - `type: "wait_20261101"`

                      - `name: "wait"`

                        Name of the tool.

                        This is how the tool will be called by the model and in `tool_use` blocks.

                      - `cache_control: optional BetaCacheControlEphemeral or null`

                        Create a cache control breakpoint at this content block.

                      - `max_wait_seconds: optional number`

                        The longest that one wait may last, in seconds. The model is told this limit. The API does not enforce it, so your code must end the wait.

                        minimum: 1, maximum: 86400

            - `BetaResponseToolRemovalBlock object`

              An entry of a `compaction` block's `tool_changes`: a tool of the
              request's `tools` (or an MCP tool or toolset) that the compacted range
              withdrew. Send it back unchanged.

              - `type: "tool_removal"`

                default: tool_removal

              - `tool: BetaResponseToolChangeToolReference or BetaResponseToolChangeMCPToolReference or BetaResponseToolChangeMCPToolsetReference`

                A reference to the withdrawn `tools` entry, MCP tool or MCP toolset.

                - `BetaResponseToolChangeToolReference object`

                  Reference to a single tool, by the name the model uses to call it, as
                  a `compaction` block's `tool_changes` entry reports it: a tool
                  declared in `tools` or defined by an earlier `tool_addition` block.
                  Send it back unchanged with the block.

                - `BetaResponseToolChangeMCPToolReference object`

                  Reference to a single MCP tool, by its server and its name on that
                  server, as a `compaction` block's `tool_changes` entry reports it.
                  Send it back unchanged with the block.

                - `BetaResponseToolChangeMCPToolsetReference object`

                  Reference to every tool in the named MCP server's toolset, as a
                  `compaction` block's `tool_changes` entry reports it. Send it back
                  unchanged with the block.

        - `BetaFallbackBlock object`

          Marks the point in `content` where one model's output gives way to the next.

          One block appears per hop where a preceding model actually ran this turn and
          declined. A turn where no preceding model ran and declined has no such
          boundary and carries no block — the signal for whether a fallback model
          served the response is the presence of a `fallback_message` entry in
          `usage.iterations`, not this block.

          The block is treated like a server-tool content block for streaming: it
          arrives via the standard `content_block_start` / `content_block_stop`
          pair and carries no deltas.

          - `type: "fallback"`

            default: fallback

          - `from: BetaFallbackInfo`

            The model whose output ends at this point — the model that declined at this hop. When the declining hop is the requested model, its `model` echoes the top-level `model` string the caller sent (alias or canonical); when the declining hop is a fallback model, its `model` is that model's canonical id.

            - `model: Model`

              The model that will complete your prompt.

              See [models](https://docs.anthropic.com/en/docs/models-overview) for additional details and options.

          - `to: BetaFallbackInfo`

            The fallback model producing the content that follows this block. Its `model` is always the canonical id.

          - `trigger: BetaFallbackRefusalTrigger`

            What caused the `from` model to hand over at this hop.

            - `type: "refusal"`

              default: refusal

            - `category: "cyber" or "bio" or "frontier_llm" or 3 more or null`

              The policy category that triggered the `from` model's refusal at this hop. `null` when the refusal doesn't map to a named category. Same vocabulary as `stop_details.category`.

              - `"cyber"`

                The request could enable cyber harm, such as malware or exploit development. Benign cybersecurity work can also trigger this category.

              - `"bio"`

                The request could enable biological harm, such as dangerous lab methods. Beneficial life sciences work can also trigger this category.

              - `"frontier_llm"`

                The request may involve work that could speed up frontier AI development. Adjacent AI research work can also trigger this category.

              - `"reasoning_extraction"`

                The request asks the model to reproduce its internal reasoning in the response text. To get reasoning in a structured form instead, use [adaptive thinking](https://platform.claude.com/docs/en/build-with-claude/adaptive-thinking?sdk=http).

              - `"general_harms"`

                The request could be related to an area that was determined as harmful. Benign work might sometimes trigger this category.

              - `"cryptanalysis"`

                The request could help with research aimed at breaking widely used cryptography deployed in real-world systems, including legacy or deprecated schemes, or at solving the math problems that this cryptography relies on. Benign math and cybersecurity work can also trigger this category.

        - `BetaMCPToolListingBlock object`

          The tool listing the server fetched from an MCP server while producing
          this response. Send the assistant message back unchanged, this block
          included, so later requests use this listing instead of asking the MCP
          server again.

          - `type: "mcp_tool_listing"`

            default: mcp_tool_listing

          - `mcp_server_name: string`

          - `tools: array of BetaMCPTool`

            - `input_schema: map[unknown]`

            - `name: string`

            - `description: optional string`

      - `context_management: BetaContextManagementResponse or null`

        Context management response.

        Information about context management strategies applied during the request.

        - `applied_edits: array of BetaClearToolUses20250919EditResponse or BetaClearThinking20251015EditResponse`

          List of context management edits that were applied.

          - `BetaClearToolUses20250919EditResponse object`

            - `type: "clear_tool_uses_20250919"`

              The type of context management edit applied.

              default: clear_tool_uses_20250919

            - `cleared_input_tokens: number`

              Number of input tokens cleared by this edit.

              minimum: 0

            - `cleared_tool_uses: number`

              Number of tool uses that were cleared.

              minimum: 0

          - `BetaClearThinking20251015EditResponse object`

            - `type: "clear_thinking_20251015"`

              The type of context management edit applied.

              default: clear_thinking_20251015

            - `cleared_input_tokens: number`

              Number of input tokens cleared by this edit.

              minimum: 0

            - `cleared_thinking_turns: number`

              Number of thinking turns that were cleared.

              minimum: 0

      - `diagnostics: BetaDiagnostics or null`

        Request-level diagnostics. `null` when the request did not supply `diagnostics`, or when it did and no prompt-cache divergence was detected.

        - `cache_miss_reason: BetaCacheMissReason or null`

          Explains why the prompt cache could not fully reuse the prefix from the request identified by `diagnostics.previous_message_id`. `null` means diagnosis is still pending — the response was serialized before the background comparison completed.

          - `BetaCacheMissModelChanged object`

            A `cache_miss_reason` for a request whose `model` or `speed` differs from the previous request's.

            See the [cache diagnostics guide](https://platform.claude.com/docs/en/build-with-claude/cache-diagnostics?sdk=http#cache-miss-reason-types) to learn what to change for each reason.

            - `type: "model_changed"`

              default: model_changed

            - `cache_missed_input_tokens: number`

              Approximate number of input tokens that would have been read from cache had the prefix matched the previous request.

          - `BetaCacheMissSystemChanged object`

            A `cache_miss_reason` for a request whose `system` differs from the previous request's.

            See the [cache diagnostics guide](https://platform.claude.com/docs/en/build-with-claude/cache-diagnostics?sdk=http#cache-miss-reason-types) to learn what to change for each reason.

            - `type: "system_changed"`

              default: system_changed

            - `cache_missed_input_tokens: number`

              Approximate number of input tokens that would have been read from cache had the prefix matched the previous request.

          - `BetaCacheMissToolsChanged object`

            A `cache_miss_reason` for a request whose `tools` differ from the previous request's, for example because tools were added, removed, or reordered.

            See the [cache diagnostics guide](https://platform.claude.com/docs/en/build-with-claude/cache-diagnostics?sdk=http#cache-miss-reason-types) to learn what to change for each reason.

            - `type: "tools_changed"`

              default: tools_changed

            - `cache_missed_input_tokens: number`

              Approximate number of input tokens that would have been read from cache had the prefix matched the previous request.

          - `BetaCacheMissMessagesChanged object`

            A `cache_miss_reason` for a request whose `messages` differ from the previous request's in an earlier entry, instead of only having entries appended. The `model`, `system`, and `tools` match.

            See the [cache diagnostics guide](https://platform.claude.com/docs/en/build-with-claude/cache-diagnostics?sdk=http#cache-miss-reason-types) to learn what to change for each reason.

            - `type: "messages_changed"`

              default: messages_changed

            - `cache_missed_input_tokens: number`

              Approximate number of input tokens that would have been read from cache had the prefix matched the previous request.

          - `BetaCacheMissPreviousMessageNotFound object`

            A `cache_miss_reason` for when the API doesn't have a stored record of the request that `diagnostics.previous_message_id` references.

            This doesn't mean that this request changed.

            See the [cache diagnostics guide](https://platform.claude.com/docs/en/build-with-claude/cache-diagnostics?sdk=http#cache-miss-reason-types) to learn what to change for each reason.

            - `type: "previous_message_not_found"`

              default: previous_message_not_found

          - `BetaCacheMissUnavailable object`

            A `cache_miss_reason` for when the API can't give a diagnosis. The request itself was processed normally.

            This includes a request whose `model`, `system`, and `tools` match the previous request's but whose other prompt-affecting parameters, such as `thinking` or `tool_choice`, differ.

            See the [cache diagnostics guide](https://platform.claude.com/docs/en/build-with-claude/cache-diagnostics?sdk=http#cache-miss-reason-types) to learn what to change for each reason.

            - `type: "unavailable"`

              default: unavailable

      - `model: Model`

        The model that will complete your prompt.

        See [models](https://docs.anthropic.com/en/docs/models-overview) for additional details and options.

      - `role: "assistant"`

        Conversational role of the generated message.

        This will always be `"assistant"`.

        default: assistant

      - `stop_details: BetaStopDetails or null`

        Structured information about why model output stopped.

        This is `null` when the `stop_reason` has no additional detail to report.

        - `BetaRefusalStopDetails object`

          Structured information about a refusal.

          - `type: "refusal"`

            default: refusal

          - `category: "cyber" or "bio" or "frontier_llm" or 3 more or null`

            The policy category that triggered the refusal.

            `null` when the refusal doesn't map to a named category.

            - `"cyber"`

              The request could enable cyber harm, such as malware or exploit development. Benign cybersecurity work can also trigger this category.

            - `"bio"`

              The request could enable biological harm, such as dangerous lab methods. Beneficial life sciences work can also trigger this category.

            - `"frontier_llm"`

              The request may involve work that could speed up frontier AI development. Adjacent AI research work can also trigger this category.

            - `"reasoning_extraction"`

              The request asks the model to reproduce its internal reasoning in the response text. To get reasoning in a structured form instead, use [adaptive thinking](https://platform.claude.com/docs/en/build-with-claude/adaptive-thinking?sdk=http).

            - `"general_harms"`

              The request could be related to an area that was determined as harmful. Benign work might sometimes trigger this category.

            - `"cryptanalysis"`

              The request could help with research aimed at breaking widely used cryptography deployed in real-world systems, including legacy or deprecated schemes, or at solving the math problems that this cryptography relies on. Benign math and cybersecurity work can also trigger this category.

          - `explanation: string or null`

            Human-readable explanation of the refusal.

            This text is not guaranteed to be stable. `null` when no explanation is available for the category.

          - `fallback_credit_token: string or null`

            Opaque code that refunds the cache-miss cost when retrying this refused
            request on the fallback model. Pass it as `fallback_credit_token` on the
            retry request. Expires 5 minutes after the refusal.

            The retry is sent either with the same request body (`system`, `messages`,
            `tools`, and other render-shaping fields), or with the same body plus one
            appended `assistant` message whose content is the partial text (with any
            trailing whitespace stripped from the final text block) and paired
            server-tool blocks from this refusal — which also authorizes that
            appended turn as an assistant-prefill continuation on models that otherwise
            disallow prefill. A token minted mid-server-tool-loop whose partial content
            was continuable may only be redeemed the second way — if a same-body retry
            is rejected with a 400 saying the token must be redeemed by continuing the
            partial response, retry the second way instead. Either way: same workspace,
            same platform; a mismatch is a 400. Resending a token for an already-warm
            prefix is permitted but yields no additional credit.

            `null` when the refused model isn't eligible for a fallback credit.

          - `fallback_has_prefill_claim: boolean or null`

            Whether the accompanying `fallback_credit_token` may be redeemed with the
            appended-assistant retry form. Only set when `fallback_credit_token` is
            present.

            `true`: retry by resending the same request body plus one appended
            `assistant` message whose content is this response's `content` with any
            trailing whitespace stripped from the final text block and unpaired
            `tool_use` blocks omitted (the same appended-turn shape described on
            `fallback_credit_token`), with the token attached. `false`: retry by
            resending the original request body unchanged, with the token attached —
            the appended-assistant form is not available for this refusal (no
            continuable partial content, or the request uses `output_format` or a
            `tool_choice` that forces tool use). One exception: when the request used
            `output_format` or a forced `tool_choice` and the refusal arrived after
            server tools (including MCP connector tools) had already executed, the
            token may not be redeemable by either retry form; if the exact-body retry
            is then rejected with a 400 saying the token must be redeemed by
            continuing the partial response, discard the token and retry without it.

            Advisory: if an appended-assistant retry is rejected with a 400 despite
            `true`, fall back to resending the original request body with the token.

          - `recommended_model: string or null`

            The server's suggested retry target for this refusal. Populated when a fallback attempt could not be made (the fallback model's rate limit was exhausted, or it was overloaded); names the fallback model the caller can retry directly. Null otherwise.

          - `resumption: BetaRefusalStopDetailsResumption or null`

            Whether another model can take over the turn with a token. `null` when the request does not enable `resumption`. When it is set, `fallback_credit_token` and `fallback_has_prefill_claim` are `null`.

            - `BetaResumptionAvailableOnOtherModel object`

              This refusal has a token for another model.

              - `type: "available_on_other_model"`

                default: available_on_other_model

              - `token: string`

                Opaque token that lets another model take over the turn. Send the request again with `model` set to a permitted fallback target of the model that refused, without `fallbacks`, and with `resumption` set to `{"type": "enabled", "token": "..."}`, using this value as the token. To continue the turn, end `messages` in all of the complete blocks of the turn. To start again, send none of them. The token expires 5 minutes after the refusal.

            - `BetaResumptionUnavailable object`

              This stop has no token.

              - `type: "unavailable"`

                default: unavailable

        - `BetaPauseStopDetails object`

          The server paused the turn. The caller continues it by sending the request again with the response's content at the end of `messages` in an `assistant` message. That request also sends the token, or disables `resumption`.

          - `type: "pause_turn"`

            default: pause_turn

          - `resumption: BetaStopDetailsResumption`

            Whether this stop has a token.

            - `BetaResumptionAvailable object`

              This stop has a token.

              - `type: "available"`

                default: available

              - `token: string`

                Opaque token that continues the turn. Send the request again with the response's content at the end of `messages` in an `assistant` message, and `resumption` set to `{"type": "enabled", "token": "..."}`, using this value as the token.

                Store the token and send it back unchanged, within 24 hours. It can be far larger than the rest of the response, and its size and encoding can change.

            - `BetaResumptionUnavailable object`

              This stop has no token.

        - `BetaMaxTokensStopDetails object`

          The response reached `max_tokens`.

          - `type: "max_tokens"`

            default: max_tokens

          - `resumption: BetaStopDetailsResumption`

            Whether this stop has a token.

        - `BetaServerTimeoutStopDetails object`

          The response reached the server timeout.

          - `type: "server_timeout"`

            default: server_timeout

          - `resumption: BetaStopDetailsResumption`

            Whether this stop has a token.

        - `BetaEndTurnStopDetails object`

          The model reached a natural stopping point.

          - `type: "end_turn"`

            default: end_turn

        - `BetaToolUseStopDetails object`

          The model called one or more tools.

          - `type: "tool_use"`

            default: tool_use

        - `BetaStopSequenceStopDetails object`

          The model wrote a stop sequence.

          - `type: "stop_sequence"`

            default: stop_sequence

        - `BetaCompactionStopDetails object`

          The server compacted the conversation.

          - `type: "compaction"`

            default: compaction

        - `BetaModelContextWindowExceededStopDetails object`

          The turn filled the model's context window.

          - `type: "model_context_window_exceeded"`

            default: model_context_window_exceeded

        - `BetaSchemaEnforcementFailedStopDetails object`

          The model's output didn't match your schema.

          - `type: "schema_enforcement_failed"`

            default: schema_enforcement_failed

      - `stop_reason: BetaStopReason or null`

        The reason the response stopped.

        Possible values:

        * `"end_turn"`: The model reached a natural stopping point.
        * `"max_tokens"`: The response reached your `max_tokens` limit or the model's maximum.
        * `"stop_sequence"`: The model generated one of your `stop_sequences`.
        * `"tool_use"`: The model called one or more tools.
        * `"pause_turn"`: The API paused a long-running turn. To continue, send the response back as-is in another request.
        * `"refusal"`: Streaming classifiers intervened to handle a possible policy violation.
        * `"model_context_window_exceeded"`: The model reached its context window limit.
        * `"schema_enforcement_failed"`: The model's output didn't match the schema of your output format or strict tool. Discard the response, and don't run its tool calls.

        This value is null only in the `message_start` event of a streaming response.

        - `"end_turn"`

        - `"max_tokens"`

        - `"stop_sequence"`

        - `"tool_use"`

        - `"pause_turn"`

        - `"server_timeout"`

        - `"compaction"`

        - `"refusal"`

        - `"model_context_window_exceeded"`

        - `"schema_enforcement_failed"`

      - `stop_sequence: string or null`

        Which custom stop sequence was generated, if any.

        This value will be a non-null string if one of your custom stop sequences was generated.

      - `usage: BetaUsage`

        Billing and rate-limit usage.

        Anthropic's API bills and rate-limits by token counts, as tokens represent the underlying cost to our systems.

        Under the hood, the API transforms requests into a format suitable for the model. The model's output then goes through a parsing stage before becoming an API response. As a result, the token counts in `usage` will not match one-to-one with the exact visible content of an API request or response.

        For example, `output_tokens` will be non-zero, even for an empty string response from Claude.

        Total input tokens in a request is the summation of `input_tokens`, `cache_creation_input_tokens`, and `cache_read_input_tokens`.

        - `cache_creation: BetaCacheCreation or null`

          Breakdown of cached tokens by TTL

          - `ephemeral_1h_input_tokens: number`

            The number of input tokens used to create the 1 hour cache entry.

            default: 0, minimum: 0

          - `ephemeral_5m_input_tokens: number`

            The number of input tokens used to create the 5 minute cache entry.

            default: 0, minimum: 0

        - `cache_creation_input_tokens: number or null`

          The number of input tokens used to create the cache entry.

          minimum: 0

        - `cache_read_input_tokens: number or null`

          The number of input tokens read from the cache.

          minimum: 0

        - `fallback_credit: BetaFallbackCreditUsage or null`

          Outcome of the `fallback_credit_token` presented on this request.

          Present on every response to a non-batch request that carried a
          `fallback_credit_token`, in either redemption mode; absent otherwise (batch
          items accept and ignore the token and carry no outcome object).

          - `status: BetaFallbackCreditRedeemed or BetaFallbackCreditNotApplied`

            Whether the fallback-credit reprice was applied to this response's billing.

            A union discriminated on `type`. `redeemed`: the retry is billed as if
            the conversation had been on the retry model all along — including when the
            resulting shift is zero because there was nothing to move. `not_applied`:
            no reprice was applied; the arm's `reason` says why.

            - `BetaFallbackCreditRedeemed object`

              The reprice was applied: the retry is billed as if the conversation
              had been on the retry model all along.

              - `type: "redeemed"`

                default: redeemed

            - `BetaFallbackCreditNotApplied object`

              No reprice was applied; `reason` says why.

              - `type: "not_applied"`

                default: not_applied

              - `reason: "body_mismatch" or "continuation_excluded" or "continuation_only" or 9 more`

                Why the reprice was not applied.

                A closed enum; additions to the redemption-check vocabulary arrive as
                deliberate schema updates.

                - `"body_mismatch"`

                - `"continuation_excluded"`

                - `"continuation_only"`

                - `"expired"`

                - `"invalid_target_model"`

                - `"not_enabled"`

                - `"reprice_unavailable"`

                - `"temporarily_unavailable"`

                - `"variant_fields_present"`

                - `"wrong_organization"`

                - `"wrong_platform"`

                - `"wrong_workspace"`

              - `remove_to_redeem: optional array of string or null`

                Request fields to remove before retrying, so the retry can redeem this
                token.

                Present exactly when `reason` is `variant_fields_present` — never null,
                never an empty array; absent otherwise. Fields are named only from your own request, and only after
                the sealed variant hash matched. A served best-effort retry has already
                been billed at normal price; nothing redeems retroactively, but a corrected
                re-send inside the token's five-minute window can still redeem.

        - `inference_geo: string or null`

          The geographic region where inference was performed for this request.

        - `input_tokens: number`

          The number of input tokens which were used.

          minimum: 0

        - `iterations: BetaIterationsUsage or null`

          Per-iteration token usage breakdown.

          Each entry represents one sampling iteration, with its own input/output token counts and cache statistics, discriminated by `type`. For `message` entries (model sampling iterations, such as the turns of a server-side tool use loop), this allows you to:

          - Calculate the context window size from the last `message` entry
          - Understand token accumulation across server-side tool use loops

          A `compaction` entry reports the token usage of the compaction operation itself — the server-side request that summarizes the context being closed — NOT the size of the context that was compacted away, and its token counts can be much smaller than that closed context (for example, a compaction that closes a ~200k-token context can report only a few thousand tokens). Do not derive the context window size from a `compaction` entry, even when it is the last entry. A `compaction` entry's tokens are not included in the top-level `usage` fields. When an input-token trigger is in effect (the default — 150,000 tokens unless configured otherwise), each `compaction` entry closes a context that had reached at least that threshold, though the context can exceed it by the final iteration's output and tool results.

          - `BetaMessageIterationUsage object`

            Token usage for a sampling iteration.

            - `type: "message"`

              Usage for a sampling iteration

              default: message

            - `cache_creation: BetaCacheCreation or null`

              Breakdown of cached tokens by TTL

            - `cache_creation_input_tokens: number`

              The number of input tokens used to create the cache entry.

              default: 0, minimum: 0

            - `cache_read_input_tokens: number`

              The number of input tokens read from the cache.

              default: 0, minimum: 0

            - `input_tokens: number`

              The number of input tokens which were used.

              minimum: 0

            - `model: Model or null`

              The model that will complete your prompt.

              See [models](https://docs.anthropic.com/en/docs/models-overview) for additional details and options.

            - `output_tokens: number`

              The number of output tokens which were used.

              minimum: 0

          - `BetaCompactionIterationUsage object`

            Token usage for a compaction iteration.

            - `type: "compaction"`

              Usage for a compaction iteration

              default: compaction

            - `cache_creation: BetaCacheCreation or null`

              Breakdown of cached tokens by TTL

            - `cache_creation_input_tokens: number`

              The number of input tokens used to create the cache entry.

              default: 0, minimum: 0

            - `cache_read_input_tokens: number`

              The number of input tokens read from the cache.

              default: 0, minimum: 0

            - `input_tokens: number`

              The number of input tokens which were used.

              minimum: 0

            - `output_tokens: number`

              The number of output tokens which were used.

              minimum: 0

          - `BetaAdvisorMessageIterationUsage object`

            Token usage for an advisor sub-inference iteration.

            - `type: "advisor_message"`

              Usage for an advisor sub-inference iteration

              default: advisor_message

            - `cache_creation: BetaCacheCreation or null`

              Breakdown of cached tokens by TTL

            - `cache_creation_input_tokens: number`

              The number of input tokens used to create the cache entry.

              default: 0, minimum: 0

            - `cache_read_input_tokens: number`

              The number of input tokens read from the cache.

              default: 0, minimum: 0

            - `input_tokens: number`

              The number of input tokens which were used.

              minimum: 0

            - `model: Model`

              The model that will complete your prompt.

              See [models](https://docs.anthropic.com/en/docs/models-overview) for additional details and options.

            - `output_tokens: number`

              The number of output tokens which were used.

              minimum: 0

          - `BetaFallbackMessageIterationUsage object`

            Token usage for the fallback-model attempt of a server-side fallback request.

            The terminal entry of a fallback-served turn: when a fallback hop's
            output is the returned message, the entry for the iteration that
            completed it carries this type in place of `message`. A declined hop
            and the serving hop's earlier tool-loop iterations produce `message`
            entries. Whether a fallback model served the response is signalled by
            the presence of this entry in `usage.iterations`.

            - `type: "fallback_message"`

              Usage for the fallback-model attempt that served the response

              default: fallback_message

            - `cache_creation: BetaCacheCreation or null`

              Breakdown of cached tokens by TTL

            - `cache_creation_input_tokens: number`

              The number of input tokens used to create the cache entry.

              default: 0, minimum: 0

            - `cache_read_input_tokens: number`

              The number of input tokens read from the cache.

              default: 0, minimum: 0

            - `input_tokens: number`

              The number of input tokens which were used.

              minimum: 0

            - `model: Model`

              The model that will complete your prompt.

              See [models](https://docs.anthropic.com/en/docs/models-overview) for additional details and options.

            - `output_tokens: number`

              The number of output tokens which were used.

              minimum: 0

        - `output_tokens: number`

          The number of output tokens which were used.

          minimum: 0

        - `output_tokens_details: BetaOutputTokensDetails or null`

          Breakdown of output tokens by category.

          `output_tokens` remains the inclusive, authoritative total used for billing.
          This object provides a read-only decomposition for observability — for example,
          how many of the billed output tokens were spent on internal reasoning that may
          have been summarized before being returned to you.

          - `thinking_tokens: number`

            Number of output tokens the model generated as internal reasoning, including
            the thinking-block delimiter tokens.

            Reflects the raw reasoning the model produced, not the (possibly shorter)
            summarized thinking text returned in the response body. It may differ from the model's exact
            generation count by a small number of tokens. Always ≤ `output_tokens`;
            `output_tokens - thinking_tokens` approximates the non-reasoning output.

            default: 0, minimum: 0

        - `server_tool_use: BetaServerToolUsage or null`

          The number of server tool requests.

          - `web_fetch_requests: number`

            The number of web fetch tool requests.

            default: 0, minimum: 0

          - `web_search_requests: number`

            The number of web search tool requests.

            default: 0, minimum: 0

        - `service_tier: "standard" or "priority" or "batch" or null`

          If the request used the priority, standard, or batch tier.

          - `"standard"`

          - `"priority"`

          - `"batch"`

        - `speed: "standard" or "fast" or null`

          The inference speed mode used for this request.

          - `"standard"`

          - `"fast"`

      - `incomplete_content: optional array of BetaIncompleteContentBlock`

        The block that was left out of `content` because the response stopped before the block finished. `[]` when no block was left out or the block is not shown, and in `message_start`: a streaming client builds the list from the block that closes with `incomplete: true`. Do not send an item back in a request.

        - `BetaIncompleteTextBlock object`

          - `type: "incomplete_text"`

            default: incomplete_text

          - `citations: array of BetaTextCitation or null`

            - `BetaCitationCharLocation object`

            - `BetaCitationPageLocation object`

            - `BetaCitationContentBlockLocation object`

            - `BetaCitationsWebSearchResultLocation object`

            - `BetaCitationSearchResultLocation object`

          - `text: string`

        - `BetaIncompleteThinkingBlock object`

          - `type: "incomplete_thinking"`

            default: incomplete_thinking

          - `thinking: string`

        - `BetaIncompleteToolUseBlock object`

          - `type: "incomplete_tool_use"`

            default: incomplete_tool_use

          - `name: string`

          - `partial_json: string`

            The input so far. It can be empty, and it can be invalid JSON.

          - `tool_use_id: string`

          - `toolset_name: string or null`

          - `caller: optional BetaToolUseCaller`

            Which party invoked the tool call: the model directly, or a server tool on its behalf.

            - `BetaDirectCaller object`

              Tool invocation directly from the model.

            - `BetaServerToolCaller object`

              Tool invocation generated by a server-side tool.

            - `BetaServerToolCaller20260120 object`

        - `BetaIncompleteServerToolUseBlock object`

          - `type: "incomplete_server_tool_use"`

            default: incomplete_server_tool_use

          - `name: string`

          - `partial_json: string`

            The input so far. It can be empty, and it can be invalid JSON.

          - `tool_use_id: string`

          - `caller: optional BetaToolUseCaller`

            Which party invoked the tool call: the model directly, or a server tool on its behalf.

        - `BetaIncompleteMCPToolUseBlock object`

          - `type: "incomplete_mcp_tool_use"`

            default: incomplete_mcp_tool_use

          - `name: string`

          - `partial_json: string`

            The input so far. It can be empty, and it can be invalid JSON.

          - `server_name: string`

          - `tool_use_id: string`

      - `input_transformations: optional array of BetaInputTransformation or null`

        Changes the API made to the request's input before showing it to the model,
        and blocks that failed a binding check but were left unchanged: one entry per
        block, in request order. Two entry types today. `thinking_dropped` — a
        `thinking`, `redacted_thinking` or `connector_text` block from the request's
        `messages` that was removed from the prompt instead of being shown to the
        model because it failed a binding check. `thinking_mismatch_allowed` — a
        `thinking` or `redacted_thinking` block that failed the conversation check
        (the conversation before it differs from the one it was created in, or it
        carries no record of one on a model that requires it) and was shown to the
        model all the same, because that check is not enforced for this request.
        More entry types may be added over time; ignore types you do not recognize.

        Requires `anthropic-beta: thinking-binding-controls-2026-08-01`. With this
        header, models that support extended thinking always return this array, even
        if it's empty (`[]`). Without the header, the API can still remove blocks but
        won't report them. Removed blocks don't count toward `usage.input_tokens`;
        blocks left in place do. When streaming, the array arrives in `message_start`.
        If a `message_delta` event sends the array again, use the last copy. After a
        mid-stream server-side model fallback, that copy lists the entries for the
        model that served the response.

        - `BetaThinkingDroppedInputTransformation object`

          - `type: "thinking_dropped"`

            Always `thinking_dropped` for this entry type.

            default: thinking_dropped

          - `path: string`

            Where the removed block was in your request, as `messages.{i}.content.{j}`:
            `i` indexes the `messages` array you sent and `j` that message's `content`
            array — the same form error messages use.

          - `reason: "model_binding_mismatch" or "prefix_binding_mismatch" or "organization_binding_mismatch" or "end_user_binding_mismatch"`

            Which binding check removed the block: `model_binding_mismatch` — it was
            created by a model whose reasoning the requested model may not read;
            `prefix_binding_mismatch` — the conversation before it differs from the
            conversation it was created in (the rest of that turn's consecutive thinking
            blocks are removed with it, each with this reason);
            `organization_binding_mismatch` — it was created under a different
            organization (an Anthropic organization, AWS account or Google Cloud project)
            and this organization is not one of its additional organizations;
            `end_user_binding_mismatch` — it was created for a different end user, or
            was removed by the consumer-organization binding. A block that would fail
            several checks reports one reason, in this order of precedence:
            `organization_binding_mismatch`, `end_user_binding_mismatch`,
            `model_binding_mismatch`, `prefix_binding_mismatch`.

            - `"model_binding_mismatch"`

            - `"prefix_binding_mismatch"`

            - `"organization_binding_mismatch"`

            - `"end_user_binding_mismatch"`

        - `BetaThinkingMismatchAllowedInputTransformation object`

          - `type: "thinking_mismatch_allowed"`

            Always `thinking_mismatch_allowed` for this entry type.

            default: thinking_mismatch_allowed

          - `path: string`

            Where the block is in your request, as `messages.{i}.content.{j}`:
            `i` indexes the `messages` array you sent and `j` that message's `content`
            array — the same form error messages use.

          - `reason: "model_binding_mismatch" or "prefix_binding_mismatch" or "organization_binding_mismatch" or "end_user_binding_mismatch"`

            Which binding check the block failed; the block was shown to the model all
            the same. Always `prefix_binding_mismatch` today — the conversation before
            the block differs from the conversation it was created in, or the block
            carries no record of one on a model that requires it. Were the check
            enforced for this request, the block would have been removed or the request
            rejected (`thinking.block_binding.prefix_mismatch_behavior`). A removal also
            takes the rest of that turn's consecutive thinking blocks, whereas here each
            block is checked on its own, so `thinking_mismatch_allowed` entries are a
            lower bound on what enforcement would remove.

            - `"model_binding_mismatch"`

            - `"prefix_binding_mismatch"`

            - `"organization_binding_mismatch"`

            - `"end_user_binding_mismatch"`

  - `BetaRawMessageDeltaEvent object`

    - `type: "message_delta"`

      default: message_delta

    - `context_management: BetaContextManagementResponse or null`

      Information about context management strategies applied during the request

    - `delta: object`

      - `container: BetaContainer or null`

        Information about the container used in this request.

        This will be non-null if a container tool (e.g. code execution) was used.

      - `stop_details: BetaStopDetails or null`

        Structured information about why model output stopped.

        This is `null` when the `stop_reason` has no additional detail to report.

      - `stop_reason: BetaStopReason or null`

      - `stop_sequence: string or null`

    - `usage: BetaMessageDeltaUsage`

      Billing and rate-limit usage.

      Anthropic's API bills and rate-limits by token counts, as tokens represent the underlying cost to our systems.

      Under the hood, the API transforms requests into a format suitable for the model. The model's output then goes through a parsing stage before becoming an API response. As a result, the token counts in `usage` will not match one-to-one with the exact visible content of an API request or response.

      For example, `output_tokens` will be non-zero, even for an empty string response from Claude.

      Total input tokens in a request is the summation of `input_tokens`, `cache_creation_input_tokens`, and `cache_read_input_tokens`.

      - `cache_creation_input_tokens: number or null`

        The cumulative number of input tokens used to create the cache entry.

        minimum: 0

      - `cache_read_input_tokens: number or null`

        The cumulative number of input tokens read from the cache.

        minimum: 0

      - `fallback_credit: BetaFallbackCreditUsage or null`

        Outcome of the `fallback_credit_token` presented on this request.

        Present on every response to a non-batch request that carried a
        `fallback_credit_token`, in either redemption mode; absent otherwise (batch
        items accept and ignore the token and carry no outcome object).

      - `input_tokens: number or null`

        The cumulative number of input tokens which were used.

        minimum: 0

      - `iterations: BetaIterationsUsage or null`

        Per-iteration token usage breakdown.

        Each entry represents one sampling iteration, with its own input/output token counts and cache statistics, discriminated by `type`. For `message` entries (model sampling iterations, such as the turns of a server-side tool use loop), this allows you to:

        - Calculate the context window size from the last `message` entry
        - Understand token accumulation across server-side tool use loops

        A `compaction` entry reports the token usage of the compaction operation itself — the server-side request that summarizes the context being closed — NOT the size of the context that was compacted away, and its token counts can be much smaller than that closed context (for example, a compaction that closes a ~200k-token context can report only a few thousand tokens). Do not derive the context window size from a `compaction` entry, even when it is the last entry. A `compaction` entry's tokens are not included in the top-level `usage` fields. When an input-token trigger is in effect (the default — 150,000 tokens unless configured otherwise), each `compaction` entry closes a context that had reached at least that threshold, though the context can exceed it by the final iteration's output and tool results.

      - `output_tokens: number`

        The cumulative number of output tokens which were used.

      - `output_tokens_details: BetaOutputTokensDetails or null`

        Breakdown of output tokens by category.

        `output_tokens` remains the inclusive, authoritative total used for billing.
        This object provides a read-only decomposition for observability — for example,
        how many of the billed output tokens were spent on internal reasoning that may
        have been summarized before being returned to you.

      - `server_tool_use: BetaServerToolUsage or null`

        The number of server tool requests.

    - `input_transformations: optional array of BetaInputTransformation or null`

      Changes the API made to the request's input before showing it to the model,
      and blocks that failed a binding check but were left unchanged: one entry per
      block, in request order. Two entry types today. `thinking_dropped` — a
      `thinking`, `redacted_thinking` or `connector_text` block from the request's
      `messages` that was removed from the prompt instead of being shown to the
      model because it failed a binding check. `thinking_mismatch_allowed` — a
      `thinking` or `redacted_thinking` block that failed the conversation check
      (the conversation before it differs from the one it was created in, or it
      carries no record of one on a model that requires it) and was shown to the
      model all the same, because that check is not enforced for this request.
      More entry types may be added over time; ignore types you do not recognize.

      Requires `anthropic-beta: thinking-binding-controls-2026-08-01`. With this
      header, models that support extended thinking always return this array, even
      if it's empty (`[]`). Without the header, the API can still remove blocks but
      won't report them. Removed blocks don't count toward `usage.input_tokens`;
      blocks left in place do. When streaming, the array arrives in `message_start`.
      If a `message_delta` event sends the array again, use the last copy. After a
      mid-stream server-side model fallback, that copy lists the entries for the
      model that served the response.

      - `BetaThinkingDroppedInputTransformation object`

      - `BetaThinkingMismatchAllowedInputTransformation object`

  - `BetaRawMessageStopEvent object`

    - `type: "message_stop"`

      default: message_stop

  - `BetaRawContentBlockStartEvent object`

    - `type: "content_block_start"`

      default: content_block_start

    - `content_block: BetaTextBlock or BetaThinkingBlock or BetaRedactedThinkingBlock or 15 more`

      - `BetaTextBlock object`

      - `BetaThinkingBlock object`

      - `BetaRedactedThinkingBlock object`

      - `BetaToolUseBlock object`

      - `BetaServerToolUseBlock object`

      - `BetaWebSearchToolResultBlock object`

      - `BetaWebFetchToolResultBlock object`

      - `BetaAdvisorToolResultBlock object`

      - `BetaCodeExecutionToolResultBlock object`

      - `BetaBashCodeExecutionToolResultBlock object`

      - `BetaTextEditorCodeExecutionToolResultBlock object`

      - `BetaToolSearchToolResultBlock object`

      - `BetaMCPToolUseBlock object`

      - `BetaMCPToolResultBlock object`

      - `BetaContainerUploadBlock object`

        Response model for a file uploaded to the container.

      - `BetaCompactionBlock object`

        A summary that stands in for the messages it summarizes.

        A block that carries a `signature` (the compact-2026-09-04 beta) never has
        null content. A block without a `signature` has null content when no
        summary was produced. A block with null content can be sent back as
        returned, and the server ignores it.

      - `BetaFallbackBlock object`

        Marks the point in `content` where one model's output gives way to the next.

        One block appears per hop where a preceding model actually ran this turn and
        declined. A turn where no preceding model ran and declined has no such
        boundary and carries no block — the signal for whether a fallback model
        served the response is the presence of a `fallback_message` entry in
        `usage.iterations`, not this block.

        The block is treated like a server-tool content block for streaming: it
        arrives via the standard `content_block_start` / `content_block_stop`
        pair and carries no deltas.

      - `BetaMCPToolListingBlock object`

        The tool listing the server fetched from an MCP server while producing
        this response. Send the assistant message back unchanged, this block
        included, so later requests use this listing instead of asking the MCP
        server again.

    - `index: number`

  - `BetaRawContentBlockDeltaEvent object`

    - `type: "content_block_delta"`

      default: content_block_delta

    - `delta: BetaRawContentBlockDelta`

      - `BetaTextDelta object`

        - `type: "text_delta"`

          default: text_delta

        - `text: string`

      - `BetaInputJSONDelta object`

        - `type: "input_json_delta"`

          default: input_json_delta

        - `partial_json: string`

      - `BetaCitationsDelta object`

        - `type: "citations_delta"`

          default: citations_delta

        - `citation: BetaCitationCharLocation or BetaCitationPageLocation or BetaCitationContentBlockLocation or 2 more`

          - `BetaCitationCharLocation object`

          - `BetaCitationPageLocation object`

          - `BetaCitationContentBlockLocation object`

          - `BetaCitationsWebSearchResultLocation object`

          - `BetaCitationSearchResultLocation object`

      - `BetaThinkingDelta object`

        - `type: "thinking_delta"`

          default: thinking_delta

        - `estimated_tokens: number or null`

          Estimated number of thinking tokens generated since the previous count in this response. Sum the values across the response's `thinking_delta` events for a progress indicator. Present whenever the `thinking-token-count-2026-05-13` beta is set; `null` unless thinking text is being withheld (for example, when `thinking.display` is `"omitted"`) and a count is due. Each count is a non-negative multiple of a fixed quantum and the cadence is rate-limited, so this is a deliberately lossy display hint, not a billable count; `usage.output_tokens` remains authoritative.

        - `thinking: string`

          The incremental `thinking` text for this content block. Concatenate the `thinking` values of successive `thinking_delta` events to assemble the block's full `thinking` value.

      - `BetaSignatureDelta object`

        - `type: "signature_delta"`

          default: signature_delta

        - `signature: string`

          The `signature` for this thinking block: an opaque value used to verify that the block was generated by Claude when it is passed back to the API. Delivered in a `signature_delta` event just before the block's `content_block_stop` event.

      - `BetaCompactionContentBlockDelta object`

        - `type: "compaction_delta"`

          default: compaction_delta

        - `content: string or null`

        - `encrypted_content: string or null`

          Opaque metadata from prior compaction, to be round-tripped verbatim

    - `index: number`

    - `replayed: optional boolean`

      `true` when the response that returned the token already showed this output.

  - `BetaRawContentBlockStopEvent object`

    - `type: "content_block_stop"`

      default: content_block_stop

    - `index: number`

    - `incomplete: optional boolean`

      `true` when the block is left out of `content`, because the response stopped or a fallback model took over before the block was complete. A `fallback` block that follows has the same `index`. Do not run an incomplete `tool_use` block, or parse the input of an incomplete `tool_use`, `server_tool_use` or `mcp_tool_use` block. `false` when the block is in `content`.

### Beta Redacted Thinking Block

- `BetaRedactedThinkingBlock object`

  - `type: "redacted_thinking"`

    default: redacted_thinking

  - `data: string`

    The contents of this redacted thinking block, returned when portions of the model's thinking were safety-redacted. This field is opaque and encrypted, with no readable content.

    Pass `redacted_thinking` blocks back to the API unchanged when continuing a multi-turn conversation.

    See [extended thinking](https://platform.claude.com/docs/en/build-with-claude/extended-thinking?sdk=http#redacted-thinking-blocks) for details.

### Beta Redacted Thinking Block Param

- `BetaRedactedThinkingBlockParam object`

  - `type: "redacted_thinking"`

  - `data: string`

    The `data` value of this redacted thinking block, exactly as returned by the API in a previous response. Opaque and encrypted; pass it back unchanged.

### Beta Refusal Stop Details

- `BetaRefusalStopDetails object`

  Structured information about a refusal.

  - `type: "refusal"`

    default: refusal

  - `category: "cyber" or "bio" or "frontier_llm" or 3 more or null`

    The policy category that triggered the refusal.

    `null` when the refusal doesn't map to a named category.

    - `"cyber"`

      The request could enable cyber harm, such as malware or exploit development. Benign cybersecurity work can also trigger this category.

    - `"bio"`

      The request could enable biological harm, such as dangerous lab methods. Beneficial life sciences work can also trigger this category.

    - `"frontier_llm"`

      The request may involve work that could speed up frontier AI development. Adjacent AI research work can also trigger this category.

    - `"reasoning_extraction"`

      The request asks the model to reproduce its internal reasoning in the response text. To get reasoning in a structured form instead, use [adaptive thinking](https://platform.claude.com/docs/en/build-with-claude/adaptive-thinking?sdk=http).

    - `"general_harms"`

      The request could be related to an area that was determined as harmful. Benign work might sometimes trigger this category.

    - `"cryptanalysis"`

      The request could help with research aimed at breaking widely used cryptography deployed in real-world systems, including legacy or deprecated schemes, or at solving the math problems that this cryptography relies on. Benign math and cybersecurity work can also trigger this category.

  - `explanation: string or null`

    Human-readable explanation of the refusal.

    This text is not guaranteed to be stable. `null` when no explanation is available for the category.

  - `fallback_credit_token: string or null`

    Opaque code that refunds the cache-miss cost when retrying this refused
    request on the fallback model. Pass it as `fallback_credit_token` on the
    retry request. Expires 5 minutes after the refusal.

    The retry is sent either with the same request body (`system`, `messages`,
    `tools`, and other render-shaping fields), or with the same body plus one
    appended `assistant` message whose content is the partial text (with any
    trailing whitespace stripped from the final text block) and paired
    server-tool blocks from this refusal — which also authorizes that
    appended turn as an assistant-prefill continuation on models that otherwise
    disallow prefill. A token minted mid-server-tool-loop whose partial content
    was continuable may only be redeemed the second way — if a same-body retry
    is rejected with a 400 saying the token must be redeemed by continuing the
    partial response, retry the second way instead. Either way: same workspace,
    same platform; a mismatch is a 400. Resending a token for an already-warm
    prefix is permitted but yields no additional credit.

    `null` when the refused model isn't eligible for a fallback credit.

  - `fallback_has_prefill_claim: boolean or null`

    Whether the accompanying `fallback_credit_token` may be redeemed with the
    appended-assistant retry form. Only set when `fallback_credit_token` is
    present.

    `true`: retry by resending the same request body plus one appended
    `assistant` message whose content is this response's `content` with any
    trailing whitespace stripped from the final text block and unpaired
    `tool_use` blocks omitted (the same appended-turn shape described on
    `fallback_credit_token`), with the token attached. `false`: retry by
    resending the original request body unchanged, with the token attached —
    the appended-assistant form is not available for this refusal (no
    continuable partial content, or the request uses `output_format` or a
    `tool_choice` that forces tool use). One exception: when the request used
    `output_format` or a forced `tool_choice` and the refusal arrived after
    server tools (including MCP connector tools) had already executed, the
    token may not be redeemable by either retry form; if the exact-body retry
    is then rejected with a 400 saying the token must be redeemed by
    continuing the partial response, discard the token and retry without it.

    Advisory: if an appended-assistant retry is rejected with a 400 despite
    `true`, fall back to resending the original request body with the token.

  - `recommended_model: string or null`

    The server's suggested retry target for this refusal. Populated when a fallback attempt could not be made (the fallback model's rate limit was exhausted, or it was overloaded); names the fallback model the caller can retry directly. Null otherwise.

  - `resumption: BetaRefusalStopDetailsResumption or null`

    Whether another model can take over the turn with a token. `null` when the request does not enable `resumption`. When it is set, `fallback_credit_token` and `fallback_has_prefill_claim` are `null`.

    - `BetaResumptionAvailableOnOtherModel object`

      This refusal has a token for another model.

      - `type: "available_on_other_model"`

        default: available_on_other_model

      - `token: string`

        Opaque token that lets another model take over the turn. Send the request again with `model` set to a permitted fallback target of the model that refused, without `fallbacks`, and with `resumption` set to `{"type": "enabled", "token": "..."}`, using this value as the token. To continue the turn, end `messages` in all of the complete blocks of the turn. To start again, send none of them. The token expires 5 minutes after the refusal.

    - `BetaResumptionUnavailable object`

      This stop has no token.

      - `type: "unavailable"`

        default: unavailable

### Beta Refusal Stop Details Resumption

- `BetaRefusalStopDetailsResumption = BetaResumptionAvailableOnOtherModel or BetaResumptionUnavailable`

  - `BetaResumptionAvailableOnOtherModel object`

    This refusal has a token for another model.

    - `type: "available_on_other_model"`

      default: available_on_other_model

    - `token: string`

      Opaque token that lets another model take over the turn. Send the request again with `model` set to a permitted fallback target of the model that refused, without `fallbacks`, and with `resumption` set to `{"type": "enabled", "token": "..."}`, using this value as the token. To continue the turn, end `messages` in all of the complete blocks of the turn. To start again, send none of them. The token expires 5 minutes after the refusal.

  - `BetaResumptionUnavailable object`

    This stop has no token.

    - `type: "unavailable"`

      default: unavailable

### Beta Request Document Block

- `BetaRequestDocumentBlock object`

  - `type: "document"`

  - `source: BetaBase64PDFSource or BetaPlainTextSource or BetaContentBlockSource or 2 more`

    - `BetaBase64PDFSource object`

      - `type: "base64"`

      - `data: string`

        format: byte

      - `media_type: "application/pdf"`

    - `BetaPlainTextSource object`

      - `type: "text"`

      - `data: string`

      - `media_type: "text/plain"`

    - `BetaContentBlockSource object`

      - `type: "content"`

      - `content: string or array of BetaContentBlockSourceContent`

        - `string`

        - `BetaContentBlockSourceContent = array of BetaContentBlockSourceContent`

          - `BetaTextBlockParam object`

            - `type: "text"`

            - `text: string`

              minLength: 1

            - `cache_control: optional BetaCacheControlEphemeral or null`

              Create a cache control breakpoint at this content block.

              - `type: "ephemeral"`

              - `ttl: optional "5m" or "1h"`

                The time-to-live for the cache control breakpoint.

                This may be one the following values:

                - `5m`: 5 minutes
                - `1h`: 1 hour

                Defaults to `5m`. See [prompt caching pricing](https://platform.claude.com/docs/en/build-with-claude/prompt-caching?sdk=http) for details.

                - `"5m"`

                - `"1h"`

            - `citations: optional array of BetaTextCitationParam or null`

              - `BetaCitationCharLocationParam object`

                - `type: "char_location"`

                - `cited_text: string`

                - `document_index: number`

                  minimum: 0

                - `document_title: string or null`

                  minLength: 1, maxLength: 500

                - `end_char_index: number`

                - `start_char_index: number`

                  minimum: 0

              - `BetaCitationPageLocationParam object`

                - `type: "page_location"`

                - `cited_text: string`

                - `document_index: number`

                  minimum: 0

                - `document_title: string or null`

                  minLength: 1, maxLength: 500

                - `end_page_number: number`

                - `start_page_number: number`

                  minimum: 1

              - `BetaCitationContentBlockLocationParam object`

                - `type: "content_block_location"`

                - `cited_text: string`

                  The full text of the cited block range, concatenated.

                  Always equals the contents of `content[start_block_index:end_block_index]` joined together. The text block is the minimal citable unit; this field is never a substring of a single block. Not counted toward output tokens, and not counted toward input tokens when sent back in subsequent turns.

                - `document_index: number`

                  minimum: 0

                - `document_title: string or null`

                  minLength: 1, maxLength: 500

                - `end_block_index: number`

                  Exclusive 0-based end index of the cited block range in the source's `content` array.

                  Always greater than `start_block_index`; a single-block citation has `end_block_index = start_block_index + 1`.

                - `start_block_index: number`

                  0-based index of the first cited block in the source's `content` array.

                  minimum: 0

              - `BetaCitationWebSearchResultLocationParam object`

                - `type: "web_search_result_location"`

                - `cited_text: string`

                - `encrypted_index: string`

                - `title: string or null`

                  minLength: 1, maxLength: 512

                - `url: string`

                  minLength: 1

              - `BetaCitationSearchResultLocationParam object`

                - `type: "search_result_location"`

                - `cited_text: string`

                  The full text of the cited block range, concatenated.

                  Always equals the contents of `content[start_block_index:end_block_index]` joined together. The text block is the minimal citable unit; this field is never a substring of a single block. Not counted toward output tokens, and not counted toward input tokens when sent back in subsequent turns.

                - `end_block_index: number`

                  Exclusive 0-based end index of the cited block range in the source's `content` array.

                  Always greater than `start_block_index`; a single-block citation has `end_block_index = start_block_index + 1`.

                - `search_result_index: number`

                  0-based index of the cited search result among all `search_result` content blocks in the request, in the order they appear across messages and tool results.

                  Counted separately from `document_index`; server-side web search results are not included in this count.

                  minimum: 0

                - `source: string`

                - `start_block_index: number`

                  0-based index of the first cited block in the source's `content` array.

                  minimum: 0

                - `title: string or null`

          - `BetaImageBlockParam object`

            - `type: "image"`

            - `source: BetaBase64ImageSource or BetaURLImageSource or BetaFileImageSource`

              - `BetaBase64ImageSource object`

                - `type: "base64"`

                - `data: string`

                  format: byte

                - `media_type: "image/jpeg" or "image/png" or "image/gif" or "image/webp"`

                  - `"image/jpeg"`

                  - `"image/png"`

                  - `"image/gif"`

                  - `"image/webp"`

              - `BetaURLImageSource object`

                - `type: "url"`

                - `url: string`

              - `BetaFileImageSource object`

                - `type: "file"`

                - `file_id: string`

            - `cache_control: optional BetaCacheControlEphemeral or null`

              Create a cache control breakpoint at this content block.

            - `transformations: optional BetaImageTransformationsParam or null`

              Configures the transformations the server applies to this image before the model observes it. Each key names a condition the server transforms images for; its value selects the transformation applied. Omitted keys keep their default behavior, and an empty object is equivalent to omitting the field.

              - `oversized_image: optional "downsize" or "error"`

                What the server does when this image exceeds the model's maximum image size. `"downsize"` (the default) scales the image down to fit, which changes the dimensions the model observes without telling you. `"error"` instead rejects the request with a 400 error naming the image's dimensions and the largest dimensions that fit, so you can scale the image deliberately — your image is never silently scaled down.

                - `"downsize"`

                - `"error"`

    - `BetaURLPDFSource object`

      - `type: "url"`

      - `url: string`

    - `BetaFileDocumentSource object`

      - `type: "file"`

      - `file_id: string`

  - `cache_control: optional BetaCacheControlEphemeral or null`

    Create a cache control breakpoint at this content block.

  - `citations: optional BetaCitationsConfigParam or null`

    - `enabled: optional boolean`

  - `context: optional string or null`

    minLength: 1

  - `title: optional string or null`

    minLength: 1, maxLength: 500

### Beta Request MCP Server Tool Configuration

- `BetaRequestMCPServerToolConfiguration object`

  - `allowed_tools: optional array of string or null`

  - `enabled: optional boolean or null`

### Beta Request MCP Server URL Definition

- `BetaRequestMCPServerURLDefinition object`

  - `type: "url"`

  - `name: string`

  - `url: string`

  - `authorization_token: optional string or null`

  - `tool_configuration: optional BetaRequestMCPServerToolConfiguration or null`

    - `allowed_tools: optional array of string or null`

    - `enabled: optional boolean or null`

### Beta Request MCP Tool Result Block Param

- `BetaRequestMCPToolResultBlockParam object`

  - `type: "mcp_tool_result"`

  - `tool_use_id: string`

    pattern: ^[a-zA-Z0-9_-]+$

  - `cache_control: optional BetaCacheControlEphemeral or null`

    Create a cache control breakpoint at this content block.

    - `type: "ephemeral"`

    - `ttl: optional "5m" or "1h"`

      The time-to-live for the cache control breakpoint.

      This may be one the following values:

      - `5m`: 5 minutes
      - `1h`: 1 hour

      Defaults to `5m`. See [prompt caching pricing](https://platform.claude.com/docs/en/build-with-claude/prompt-caching?sdk=http) for details.

      - `"5m"`

      - `"1h"`

  - `content: optional string or array of BetaMCPToolResultContentParam`

    - `string`

    - `BetaMCPToolResultBlockParamContent = array of BetaMCPToolResultContentParam`

      - `BetaTextBlockParam object`

        - `type: "text"`

        - `text: string`

          minLength: 1

        - `cache_control: optional BetaCacheControlEphemeral or null`

          Create a cache control breakpoint at this content block.

        - `citations: optional array of BetaTextCitationParam or null`

          - `BetaCitationCharLocationParam object`

            - `type: "char_location"`

            - `cited_text: string`

            - `document_index: number`

              minimum: 0

            - `document_title: string or null`

              minLength: 1, maxLength: 500

            - `end_char_index: number`

            - `start_char_index: number`

              minimum: 0

          - `BetaCitationPageLocationParam object`

            - `type: "page_location"`

            - `cited_text: string`

            - `document_index: number`

              minimum: 0

            - `document_title: string or null`

              minLength: 1, maxLength: 500

            - `end_page_number: number`

            - `start_page_number: number`

              minimum: 1

          - `BetaCitationContentBlockLocationParam object`

            - `type: "content_block_location"`

            - `cited_text: string`

              The full text of the cited block range, concatenated.

              Always equals the contents of `content[start_block_index:end_block_index]` joined together. The text block is the minimal citable unit; this field is never a substring of a single block. Not counted toward output tokens, and not counted toward input tokens when sent back in subsequent turns.

            - `document_index: number`

              minimum: 0

            - `document_title: string or null`

              minLength: 1, maxLength: 500

            - `end_block_index: number`

              Exclusive 0-based end index of the cited block range in the source's `content` array.

              Always greater than `start_block_index`; a single-block citation has `end_block_index = start_block_index + 1`.

            - `start_block_index: number`

              0-based index of the first cited block in the source's `content` array.

              minimum: 0

          - `BetaCitationWebSearchResultLocationParam object`

            - `type: "web_search_result_location"`

            - `cited_text: string`

            - `encrypted_index: string`

            - `title: string or null`

              minLength: 1, maxLength: 512

            - `url: string`

              minLength: 1

          - `BetaCitationSearchResultLocationParam object`

            - `type: "search_result_location"`

            - `cited_text: string`

              The full text of the cited block range, concatenated.

              Always equals the contents of `content[start_block_index:end_block_index]` joined together. The text block is the minimal citable unit; this field is never a substring of a single block. Not counted toward output tokens, and not counted toward input tokens when sent back in subsequent turns.

            - `end_block_index: number`

              Exclusive 0-based end index of the cited block range in the source's `content` array.

              Always greater than `start_block_index`; a single-block citation has `end_block_index = start_block_index + 1`.

            - `search_result_index: number`

              0-based index of the cited search result among all `search_result` content blocks in the request, in the order they appear across messages and tool results.

              Counted separately from `document_index`; server-side web search results are not included in this count.

              minimum: 0

            - `source: string`

            - `start_block_index: number`

              0-based index of the first cited block in the source's `content` array.

              minimum: 0

            - `title: string or null`

      - `BetaMCPToolResultImageBlockParam object`

        An image from an MCP tool's result, sent back from an earlier response.

        - `type: "image"`

        - `source: BetaBase64ImageSource`

          The image's media type and base64 data.

          - `BetaBase64ImageSource object`

            - `type: "base64"`

            - `data: string`

              format: byte

            - `media_type: "image/jpeg" or "image/png" or "image/gif" or "image/webp"`

              - `"image/jpeg"`

              - `"image/png"`

              - `"image/gif"`

              - `"image/webp"`

        - `transformations: optional BetaImageTransformationsParam or null`

          Configures the transformations the server applies to this image before the model observes it.

          - `oversized_image: optional "downsize" or "error"`

            What the server does when this image exceeds the model's maximum image size. `"downsize"` (the default) scales the image down to fit, which changes the dimensions the model observes without telling you. `"error"` instead rejects the request with a 400 error naming the image's dimensions and the largest dimensions that fit, so you can scale the image deliberately — your image is never silently scaled down.

            - `"downsize"`

            - `"error"`

  - `is_error: optional boolean`

### Beta Request Tool Addition Block

- `BetaRequestToolAdditionBlock object`

  Mid-conversation directive to make a tool available.

  `tool` is a reference to a tool (or MCP toolset) declared in the
  request's `tools`. Under the `inline-tools-2026-09-15` beta it may
  instead be a reference to a tool defined earlier in `messages`, or a
  `tool_definition` object that carries an inline tool definition in
  `definition` (the same object a `tools` entry holds). An `mcp_toolset`
  definition also requires `mcp-client-2026-09-15` or a later MCP beta. The tool is
  offered to the model from this point in the conversation onward.

  - `type: "tool_addition"`

  - `tool: BetaToolChangeToolReference or BetaToolChangeMCPToolReference or BetaToolChangeMCPToolsetReference or BetaToolChangeToolDefinitionParam`

    - `BetaToolChangeToolReference object`

      Reference to a single tool, by the name the model uses to call it: a
      tool declared in `tools` or defined by an earlier `tool_addition`
      block. Does not accept the composed `{server}_{name}` form the server
      assigns to MCP-resolved tools; use `mcp_tool_reference` or
      `mcp_toolset_reference` for those.

      - `type: "tool_reference"`

      - `name: string`

        pattern: ^[a-zA-Z0-9_-]{1,128}$

    - `BetaToolChangeMCPToolReference object`

      Reference to a single MCP tool by its server and remote name; the
      same `server_name`/`name` pair `mcp_tool_use` carries.

      - `type: "mcp_tool_reference"`

      - `name: string`

      - `server_name: string`

    - `BetaToolChangeMCPToolsetReference object`

      Reference to every tool in the named MCP server's toolset.

      - `type: "mcp_toolset_reference"`

      - `server_name: string`

    - `BetaToolChangeToolDefinitionParam object`

      A tool defined by value: `definition` is a `tools` entry (any kind
      `tools` accepts, an MCP toolset included). An `mcp_toolset` given here
      also requires `mcp-client-2026-09-15` or a later MCP beta.

      - `type: "tool_definition"`

      - `definition: BetaToolUnion`

        - `BetaTool object`

          - `type: optional "custom" or null`

          - `input_schema: object`

            [JSON schema](https://json-schema.org/draft/2020-12) for this tool's input.

            This defines the shape of the `input` that your tool accepts and that the model will produce.

            - `type: "object"`

            - `properties: optional map[unknown] or null`

            - `required: optional array of string or null`

          - `name: string`

            Name of the tool.

            This is how the tool will be called by the model and in `tool_use` blocks.

            minLength: 1, maxLength: 128, pattern: ^[a-zA-Z0-9_-]{1,128}$

          - `allowed_callers: optional array of "direct" or "code_execution_20250825" or "code_execution_20260120" or "code_execution_20260521"`

            - `"direct"`

            - `"code_execution_20250825"`

            - `"code_execution_20260120"`

            - `"code_execution_20260521"`

          - `cache_control: optional BetaCacheControlEphemeral or null`

            Create a cache control breakpoint at this content block.

            - `type: "ephemeral"`

            - `ttl: optional "5m" or "1h"`

              The time-to-live for the cache control breakpoint.

              This may be one the following values:

              - `5m`: 5 minutes
              - `1h`: 1 hour

              Defaults to `5m`. See [prompt caching pricing](https://platform.claude.com/docs/en/build-with-claude/prompt-caching?sdk=http) for details.

              - `"5m"`

              - `"1h"`

          - `defer_loading: optional boolean`

            If true, tool will not be included in initial system prompt. Only loaded when returned via tool_reference from tool search.

          - `description: optional string`

            Description of what this tool does.

            Tool descriptions should be as detailed as possible. The more information that the model has about what the tool is and how to use it, the better it will perform. You can use natural language descriptions to reinforce important aspects of the tool input JSON schema.

          - `eager_input_streaming: optional boolean or null`

            Enable eager input streaming for this tool. When true, tool input parameters will be streamed incrementally as they are generated, and types will be inferred on-the-fly rather than buffering the full JSON output. When false, streaming is disabled for this tool even if the fine-grained-tool-streaming beta is active. When null (default), uses the default behavior based on beta headers.

          - `input_examples: optional array of map[unknown]`

          - `strict: optional boolean`

            When true, guarantees schema validation on tool names and inputs

        - `BetaToolBash20241022 object`

          - `type: "bash_20241022"`

          - `name: "bash"`

            Name of the tool.

            This is how the tool will be called by the model and in `tool_use` blocks.

          - `allowed_callers: optional array of "direct" or "code_execution_20250825" or "code_execution_20260120" or "code_execution_20260521"`

            - `"direct"`

            - `"code_execution_20250825"`

            - `"code_execution_20260120"`

            - `"code_execution_20260521"`

          - `cache_control: optional BetaCacheControlEphemeral or null`

            Create a cache control breakpoint at this content block.

          - `defer_loading: optional boolean`

            If true, tool will not be included in initial system prompt. Only loaded when returned via tool_reference from tool search.

          - `input_examples: optional array of map[unknown]`

          - `strict: optional boolean`

            When true, guarantees schema validation on tool names and inputs

        - `BetaToolBash20250124 object`

          - `type: "bash_20250124"`

          - `name: "bash"`

            Name of the tool.

            This is how the tool will be called by the model and in `tool_use` blocks.

          - `allowed_callers: optional array of "direct" or "code_execution_20250825" or "code_execution_20260120" or "code_execution_20260521"`

            - `"direct"`

            - `"code_execution_20250825"`

            - `"code_execution_20260120"`

            - `"code_execution_20260521"`

          - `cache_control: optional BetaCacheControlEphemeral or null`

            Create a cache control breakpoint at this content block.

          - `defer_loading: optional boolean`

            If true, tool will not be included in initial system prompt. Only loaded when returned via tool_reference from tool search.

          - `input_examples: optional array of map[unknown]`

          - `strict: optional boolean`

            When true, guarantees schema validation on tool names and inputs

        - `BetaCodeExecutionTool20250522 object`

          - `type: "code_execution_20250522"`

          - `name: "code_execution"`

            Name of the tool.

            This is how the tool will be called by the model and in `tool_use` blocks.

          - `allowed_callers: optional array of "direct" or "code_execution_20250825" or "code_execution_20260120" or "code_execution_20260521"`

            - `"direct"`

            - `"code_execution_20250825"`

            - `"code_execution_20260120"`

            - `"code_execution_20260521"`

          - `cache_control: optional BetaCacheControlEphemeral or null`

            Create a cache control breakpoint at this content block.

          - `defer_loading: optional boolean`

            If true, tool will not be included in initial system prompt. Only loaded when returned via tool_reference from tool search.

          - `strict: optional boolean`

            When true, guarantees schema validation on tool names and inputs

        - `BetaCodeExecutionTool20250825 object`

          - `type: "code_execution_20250825"`

          - `name: "code_execution"`

            Name of the tool.

            This is how the tool will be called by the model and in `tool_use` blocks.

          - `allowed_callers: optional array of "direct" or "code_execution_20250825" or "code_execution_20260120" or "code_execution_20260521"`

            - `"direct"`

            - `"code_execution_20250825"`

            - `"code_execution_20260120"`

            - `"code_execution_20260521"`

          - `cache_control: optional BetaCacheControlEphemeral or null`

            Create a cache control breakpoint at this content block.

          - `defer_loading: optional boolean`

            If true, tool will not be included in initial system prompt. Only loaded when returned via tool_reference from tool search.

          - `strict: optional boolean`

            When true, guarantees schema validation on tool names and inputs

        - `BetaCodeExecutionTool20260120 object`

          A `tools` entry for the code execution tool, version `code_execution_20260120`. It adds REPL state persistence to version `code_execution_20250825`.

          REPL state persistence applies with programmatic tool calling. With it, the Python interpreter state, such as variable bindings, persists across requests that reuse the container.

          See the [code execution tool guide](https://platform.claude.com/docs/en/agents-and-tools/tool-use/code-execution-tool?sdk=http#tool-versions) to learn what each tool version adds.

          - `type: "code_execution_20260120"`

          - `name: "code_execution"`

            Name of the tool.

            This is how the tool will be called by the model and in `tool_use` blocks.

          - `allowed_callers: optional array of "direct" or "code_execution_20250825" or "code_execution_20260120" or "code_execution_20260521"`

            - `"direct"`

            - `"code_execution_20250825"`

            - `"code_execution_20260120"`

            - `"code_execution_20260521"`

          - `cache_control: optional BetaCacheControlEphemeral or null`

            Create a cache control breakpoint at this content block.

          - `defer_loading: optional boolean`

            If true, tool will not be included in initial system prompt. Only loaded when returned via tool_reference from tool search.

          - `strict: optional boolean`

            When true, guarantees schema validation on tool names and inputs

        - `BetaCodeExecutionTool20260521 object`

          Code execution tool with REPL state persistence.

          - `type: "code_execution_20260521"`

          - `name: "code_execution"`

            Name of the tool.

            This is how the tool will be called by the model and in `tool_use` blocks.

          - `allowed_callers: optional array of "direct" or "code_execution_20250825" or "code_execution_20260120" or "code_execution_20260521"`

            - `"direct"`

            - `"code_execution_20250825"`

            - `"code_execution_20260120"`

            - `"code_execution_20260521"`

          - `cache_control: optional BetaCacheControlEphemeral or null`

            Create a cache control breakpoint at this content block.

          - `defer_loading: optional boolean`

            If true, tool will not be included in initial system prompt. Only loaded when returned via tool_reference from tool search.

          - `strict: optional boolean`

            When true, guarantees schema validation on tool names and inputs

        - `BetaBrowserToolset20260801 object`

          The browser toolset: a single `tools[]` entry (carrying no
          `name`) that declares the browser tool family. The model is served
          the family's tool with any members disabled via `configs` removed
          from its schema.

          - `type: "browser_toolset_20260801"`

          - `cache_control: optional BetaCacheControlEphemeral or null`

            Create a cache control breakpoint at this content block.

          - `configs: optional BetaBrowserToolsetConfigs or null`

            Sparse per-member overrides, keyed by member name. Absent, null, and {} are equivalent; a member's defaults apply wherever its key is absent.

            - `type: optional BetaBrowserTypeConfig or null`

              `type`'s config overrides.

              - `defer_loading: optional boolean or null`

                Defer loading for this member. Must resolve to the same value on every enabled member of the toolset.

              - `enabled: optional boolean or null`

                Whether this member is offered to the model. Default is per member, per the toolset's documentation. A member whose enabled resolves false is withheld from the served schema.

            - `close_tab: optional BetaBrowserCloseTabConfig or null`

              `close_tab`'s config overrides.

              - `defer_loading: optional boolean or null`

                Defer loading for this member. Must resolve to the same value on every enabled member of the toolset.

              - `enabled: optional boolean or null`

                Whether this member is offered to the model. Default is per member, per the toolset's documentation. A member whose enabled resolves false is withheld from the served schema.

            - `double_click: optional BetaBrowserDoubleClickConfig or null`

              `double_click`'s config overrides.

              - `defer_loading: optional boolean or null`

                Defer loading for this member. Must resolve to the same value on every enabled member of the toolset.

              - `enabled: optional boolean or null`

                Whether this member is offered to the model. Default is per member, per the toolset's documentation. A member whose enabled resolves false is withheld from the served schema.

            - `file_upload: optional BetaBrowserFileUploadConfig or null`

              `file_upload`'s config overrides.

              - `defer_loading: optional boolean or null`

                Defer loading for this member. Must resolve to the same value on every enabled member of the toolset.

              - `enabled: optional boolean or null`

                Whether this member is offered to the model. Default is per member, per the toolset's documentation. A member whose enabled resolves false is withheld from the served schema.

            - `find: optional BetaBrowserFindConfig or null`

              `find`'s config overrides.

              - `defer_loading: optional boolean or null`

                Defer loading for this member. Must resolve to the same value on every enabled member of the toolset.

              - `enabled: optional boolean or null`

                Whether this member is offered to the model. Default is per member, per the toolset's documentation. A member whose enabled resolves false is withheld from the served schema.

            - `form_input: optional BetaBrowserFormInputConfig or null`

              `form_input`'s config overrides.

              - `defer_loading: optional boolean or null`

                Defer loading for this member. Must resolve to the same value on every enabled member of the toolset.

              - `enabled: optional boolean or null`

                Whether this member is offered to the model. Default is per member, per the toolset's documentation. A member whose enabled resolves false is withheld from the served schema.

            - `get_page_text: optional BetaBrowserGetPageTextConfig or null`

              `get_page_text`'s config overrides.

              - `defer_loading: optional boolean or null`

                Defer loading for this member. Must resolve to the same value on every enabled member of the toolset.

              - `enabled: optional boolean or null`

                Whether this member is offered to the model. Default is per member, per the toolset's documentation. A member whose enabled resolves false is withheld from the served schema.

            - `hold_key: optional BetaBrowserHoldKeyConfig or null`

              `hold_key`'s config overrides.

              - `defer_loading: optional boolean or null`

                Defer loading for this member. Must resolve to the same value on every enabled member of the toolset.

              - `enabled: optional boolean or null`

                Whether this member is offered to the model. Default is per member, per the toolset's documentation. A member whose enabled resolves false is withheld from the served schema.

            - `hover: optional BetaBrowserHoverConfig or null`

              `hover`'s config overrides.

              - `defer_loading: optional boolean or null`

                Defer loading for this member. Must resolve to the same value on every enabled member of the toolset.

              - `enabled: optional boolean or null`

                Whether this member is offered to the model. Default is per member, per the toolset's documentation. A member whose enabled resolves false is withheld from the served schema.

            - `javascript_exec: optional BetaBrowserJavaScriptExecConfig or null`

              `javascript_exec`'s config overrides.

              - `defer_loading: optional boolean or null`

                Defer loading for this member. Must resolve to the same value on every enabled member of the toolset.

              - `enabled: optional boolean or null`

                Whether this member is offered to the model. Default is per member, per the toolset's documentation. A member whose enabled resolves false is withheld from the served schema.

            - `key: optional BetaBrowserKeyConfig or null`

              `key`'s config overrides.

              - `defer_loading: optional boolean or null`

                Defer loading for this member. Must resolve to the same value on every enabled member of the toolset.

              - `enabled: optional boolean or null`

                Whether this member is offered to the model. Default is per member, per the toolset's documentation. A member whose enabled resolves false is withheld from the served schema.

            - `left_click: optional BetaBrowserLeftClickConfig or null`

              `left_click`'s config overrides.

              - `defer_loading: optional boolean or null`

                Defer loading for this member. Must resolve to the same value on every enabled member of the toolset.

              - `enabled: optional boolean or null`

                Whether this member is offered to the model. Default is per member, per the toolset's documentation. A member whose enabled resolves false is withheld from the served schema.

            - `left_click_drag: optional BetaBrowserLeftClickDragConfig or null`

              `left_click_drag`'s config overrides.

              - `defer_loading: optional boolean or null`

                Defer loading for this member. Must resolve to the same value on every enabled member of the toolset.

              - `enabled: optional boolean or null`

                Whether this member is offered to the model. Default is per member, per the toolset's documentation. A member whose enabled resolves false is withheld from the served schema.

            - `left_mouse_down: optional BetaBrowserLeftMouseDownConfig or null`

              `left_mouse_down`'s config overrides.

              - `defer_loading: optional boolean or null`

                Defer loading for this member. Must resolve to the same value on every enabled member of the toolset.

              - `enabled: optional boolean or null`

                Whether this member is offered to the model. Default is per member, per the toolset's documentation. A member whose enabled resolves false is withheld from the served schema.

            - `left_mouse_up: optional BetaBrowserLeftMouseUpConfig or null`

              `left_mouse_up`'s config overrides.

              - `defer_loading: optional boolean or null`

                Defer loading for this member. Must resolve to the same value on every enabled member of the toolset.

              - `enabled: optional boolean or null`

                Whether this member is offered to the model. Default is per member, per the toolset's documentation. A member whose enabled resolves false is withheld from the served schema.

            - `list_tabs: optional BetaBrowserListTabsConfig or null`

              `list_tabs`'s config overrides.

              - `defer_loading: optional boolean or null`

                Defer loading for this member. Must resolve to the same value on every enabled member of the toolset.

              - `enabled: optional boolean or null`

                Whether this member is offered to the model. Default is per member, per the toolset's documentation. A member whose enabled resolves false is withheld from the served schema.

            - `middle_click: optional BetaBrowserMiddleClickConfig or null`

              `middle_click`'s config overrides.

              - `defer_loading: optional boolean or null`

                Defer loading for this member. Must resolve to the same value on every enabled member of the toolset.

              - `enabled: optional boolean or null`

                Whether this member is offered to the model. Default is per member, per the toolset's documentation. A member whose enabled resolves false is withheld from the served schema.

            - `mouse_move: optional BetaBrowserMouseMoveConfig or null`

              `mouse_move`'s config overrides.

              - `defer_loading: optional boolean or null`

                Defer loading for this member. Must resolve to the same value on every enabled member of the toolset.

              - `enabled: optional boolean or null`

                Whether this member is offered to the model. Default is per member, per the toolset's documentation. A member whose enabled resolves false is withheld from the served schema.

            - `navigate: optional BetaBrowserNavigateConfig or null`

              `navigate`'s config overrides.

              - `defer_loading: optional boolean or null`

                Defer loading for this member. Must resolve to the same value on every enabled member of the toolset.

              - `enabled: optional boolean or null`

                Whether this member is offered to the model. Default is per member, per the toolset's documentation. A member whose enabled resolves false is withheld from the served schema.

            - `new_tab: optional BetaBrowserNewTabConfig or null`

              `new_tab`'s config overrides.

              - `defer_loading: optional boolean or null`

                Defer loading for this member. Must resolve to the same value on every enabled member of the toolset.

              - `enabled: optional boolean or null`

                Whether this member is offered to the model. Default is per member, per the toolset's documentation. A member whose enabled resolves false is withheld from the served schema.

            - `read_console: optional BetaBrowserReadConsoleConfig or null`

              `read_console`'s config overrides.

              - `defer_loading: optional boolean or null`

                Defer loading for this member. Must resolve to the same value on every enabled member of the toolset.

              - `enabled: optional boolean or null`

                Whether this member is offered to the model. Default is per member, per the toolset's documentation. A member whose enabled resolves false is withheld from the served schema.

            - `read_network: optional BetaBrowserReadNetworkConfig or null`

              `read_network`'s config overrides.

              - `defer_loading: optional boolean or null`

                Defer loading for this member. Must resolve to the same value on every enabled member of the toolset.

              - `enabled: optional boolean or null`

                Whether this member is offered to the model. Default is per member, per the toolset's documentation. A member whose enabled resolves false is withheld from the served schema.

            - `read_page: optional BetaBrowserReadPageConfig or null`

              `read_page`'s config overrides.

              - `defer_loading: optional boolean or null`

                Defer loading for this member. Must resolve to the same value on every enabled member of the toolset.

              - `enabled: optional boolean or null`

                Whether this member is offered to the model. Default is per member, per the toolset's documentation. A member whose enabled resolves false is withheld from the served schema.

            - `right_click: optional BetaBrowserRightClickConfig or null`

              `right_click`'s config overrides.

              - `defer_loading: optional boolean or null`

                Defer loading for this member. Must resolve to the same value on every enabled member of the toolset.

              - `enabled: optional boolean or null`

                Whether this member is offered to the model. Default is per member, per the toolset's documentation. A member whose enabled resolves false is withheld from the served schema.

            - `screenshot: optional BetaBrowserScreenshotConfig or null`

              `screenshot`'s config overrides.

              - `defer_loading: optional boolean or null`

                Defer loading for this member. Must resolve to the same value on every enabled member of the toolset.

              - `enabled: optional boolean or null`

                Whether this member is offered to the model. Default is per member, per the toolset's documentation. A member whose enabled resolves false is withheld from the served schema.

            - `scroll: optional BetaBrowserScrollConfig or null`

              `scroll`'s config overrides.

              - `defer_loading: optional boolean or null`

                Defer loading for this member. Must resolve to the same value on every enabled member of the toolset.

              - `enabled: optional boolean or null`

                Whether this member is offered to the model. Default is per member, per the toolset's documentation. A member whose enabled resolves false is withheld from the served schema.

            - `scroll_to: optional BetaBrowserScrollToConfig or null`

              `scroll_to`'s config overrides.

              - `defer_loading: optional boolean or null`

                Defer loading for this member. Must resolve to the same value on every enabled member of the toolset.

              - `enabled: optional boolean or null`

                Whether this member is offered to the model. Default is per member, per the toolset's documentation. A member whose enabled resolves false is withheld from the served schema.

            - `switch_tab: optional BetaBrowserSwitchTabConfig or null`

              `switch_tab`'s config overrides.

              - `defer_loading: optional boolean or null`

                Defer loading for this member. Must resolve to the same value on every enabled member of the toolset.

              - `enabled: optional boolean or null`

                Whether this member is offered to the model. Default is per member, per the toolset's documentation. A member whose enabled resolves false is withheld from the served schema.

            - `triple_click: optional BetaBrowserTripleClickConfig or null`

              `triple_click`'s config overrides.

              - `defer_loading: optional boolean or null`

                Defer loading for this member. Must resolve to the same value on every enabled member of the toolset.

              - `enabled: optional boolean or null`

                Whether this member is offered to the model. Default is per member, per the toolset's documentation. A member whose enabled resolves false is withheld from the served schema.

            - `wait: optional BetaBrowserWaitConfig or null`

              `wait`'s config overrides.

              - `defer_loading: optional boolean or null`

                Defer loading for this member. Must resolve to the same value on every enabled member of the toolset.

              - `enabled: optional boolean or null`

                Whether this member is offered to the model. Default is per member, per the toolset's documentation. A member whose enabled resolves false is withheld from the served schema.

            - `zoom: optional BetaBrowserZoomConfig or null`

              `zoom`'s config overrides.

              - `defer_loading: optional boolean or null`

                Defer loading for this member. Must resolve to the same value on every enabled member of the toolset.

              - `enabled: optional boolean or null`

                Whether this member is offered to the model. Default is per member, per the toolset's documentation. A member whose enabled resolves false is withheld from the served schema.

        - `BetaToolComputerUse20241022 object`

          - `type: "computer_20241022"`

          - `display_height_px: number`

            The height of the display in pixels.

            minimum: 1

          - `display_width_px: number`

            The width of the display in pixels.

            minimum: 1

          - `name: "computer"`

            Name of the tool.

            This is how the tool will be called by the model and in `tool_use` blocks.

          - `allowed_callers: optional array of "direct" or "code_execution_20250825" or "code_execution_20260120" or "code_execution_20260521"`

            - `"direct"`

            - `"code_execution_20250825"`

            - `"code_execution_20260120"`

            - `"code_execution_20260521"`

          - `cache_control: optional BetaCacheControlEphemeral or null`

            Create a cache control breakpoint at this content block.

          - `defer_loading: optional boolean`

            If true, tool will not be included in initial system prompt. Only loaded when returned via tool_reference from tool search.

          - `display_number: optional number or null`

            The X11 display number (e.g. 0, 1) for the display.

            minimum: 0

          - `input_examples: optional array of map[unknown]`

          - `strict: optional boolean`

            When true, guarantees schema validation on tool names and inputs

        - `BetaMemoryTool20250818 object`

          - `type: "memory_20250818"`

          - `name: "memory"`

            Name of the tool.

            This is how the tool will be called by the model and in `tool_use` blocks.

          - `allowed_callers: optional array of "direct" or "code_execution_20250825" or "code_execution_20260120" or "code_execution_20260521"`

            - `"direct"`

            - `"code_execution_20250825"`

            - `"code_execution_20260120"`

            - `"code_execution_20260521"`

          - `cache_control: optional BetaCacheControlEphemeral or null`

            Create a cache control breakpoint at this content block.

          - `defer_loading: optional boolean`

            If true, tool will not be included in initial system prompt. Only loaded when returned via tool_reference from tool search.

          - `input_examples: optional array of map[unknown]`

          - `strict: optional boolean`

            When true, guarantees schema validation on tool names and inputs

        - `BetaToolComputerUse20250124 object`

          - `type: "computer_20250124"`

          - `display_height_px: number`

            The height of the display in pixels.

            minimum: 1

          - `display_width_px: number`

            The width of the display in pixels.

            minimum: 1

          - `name: "computer"`

            Name of the tool.

            This is how the tool will be called by the model and in `tool_use` blocks.

          - `allowed_callers: optional array of "direct" or "code_execution_20250825" or "code_execution_20260120" or "code_execution_20260521"`

            - `"direct"`

            - `"code_execution_20250825"`

            - `"code_execution_20260120"`

            - `"code_execution_20260521"`

          - `cache_control: optional BetaCacheControlEphemeral or null`

            Create a cache control breakpoint at this content block.

          - `defer_loading: optional boolean`

            If true, tool will not be included in initial system prompt. Only loaded when returned via tool_reference from tool search.

          - `display_number: optional number or null`

            The X11 display number (e.g. 0, 1) for the display.

            minimum: 0

          - `input_examples: optional array of map[unknown]`

          - `strict: optional boolean`

            When true, guarantees schema validation on tool names and inputs

        - `BetaToolTextEditor20241022 object`

          - `type: "text_editor_20241022"`

          - `name: "str_replace_editor"`

            Name of the tool.

            This is how the tool will be called by the model and in `tool_use` blocks.

          - `allowed_callers: optional array of "direct" or "code_execution_20250825" or "code_execution_20260120" or "code_execution_20260521"`

            - `"direct"`

            - `"code_execution_20250825"`

            - `"code_execution_20260120"`

            - `"code_execution_20260521"`

          - `cache_control: optional BetaCacheControlEphemeral or null`

            Create a cache control breakpoint at this content block.

          - `defer_loading: optional boolean`

            If true, tool will not be included in initial system prompt. Only loaded when returned via tool_reference from tool search.

          - `input_examples: optional array of map[unknown]`

          - `strict: optional boolean`

            When true, guarantees schema validation on tool names and inputs

        - `BetaToolComputerUse20251124 object`

          - `type: "computer_20251124"`

          - `display_height_px: number`

            The height of the display in pixels.

            minimum: 1

          - `display_width_px: number`

            The width of the display in pixels.

            minimum: 1

          - `name: "computer"`

            Name of the tool.

            This is how the tool will be called by the model and in `tool_use` blocks.

          - `allowed_callers: optional array of "direct" or "code_execution_20250825" or "code_execution_20260120" or "code_execution_20260521"`

            - `"direct"`

            - `"code_execution_20250825"`

            - `"code_execution_20260120"`

            - `"code_execution_20260521"`

          - `cache_control: optional BetaCacheControlEphemeral or null`

            Create a cache control breakpoint at this content block.

          - `defer_loading: optional boolean`

            If true, tool will not be included in initial system prompt. Only loaded when returned via tool_reference from tool search.

          - `display_number: optional number or null`

            The X11 display number (e.g. 0, 1) for the display.

            minimum: 0

          - `enable_zoom: optional boolean`

            Whether to enable an action to take a zoomed-in screenshot of the screen.

          - `input_examples: optional array of map[unknown]`

          - `strict: optional boolean`

            When true, guarantees schema validation on tool names and inputs

        - `BetaComputerToolset20260801 object`

          The computer toolset: a single `tools[]` entry (carrying no
          `name`) that declares the computer tool family. The model is
          served the family's tool with any members disabled via `configs`
          removed from its schema. Every member is enabled by default, zoom
          included. The single-tool options `display_number` and
          `enable_zoom` are not fields of a toolset entry — it carries only
          `type`, `configs`, and `cache_control`; zoom is controlled
          via `configs.zoom.enabled`.

          - `type: "computer_toolset_20260801"`

          - `cache_control: optional BetaCacheControlEphemeral or null`

            Create a cache control breakpoint at this content block.

          - `configs: optional BetaComputerToolsetConfigs or null`

            Sparse per-member overrides, keyed by member name. Absent, null, and {} are equivalent; a member's defaults apply wherever its key is absent.

            - `type: optional BetaComputerTypeConfig or null`

              `type`'s config overrides.

              - `defer_loading: optional boolean or null`

                Defer loading for this member. Must resolve to the same value on every enabled member of the toolset.

              - `enabled: optional boolean or null`

                Whether this member is offered to the model. Default is per member, per the toolset's documentation. A member whose enabled resolves false is withheld from the served schema.

            - `cursor_position: optional BetaComputerCursorPositionConfig or null`

              `cursor_position`'s config overrides.

              - `defer_loading: optional boolean or null`

                Defer loading for this member. Must resolve to the same value on every enabled member of the toolset.

              - `enabled: optional boolean or null`

                Whether this member is offered to the model. Default is per member, per the toolset's documentation. A member whose enabled resolves false is withheld from the served schema.

            - `double_click: optional BetaComputerDoubleClickConfig or null`

              `double_click`'s config overrides.

              - `defer_loading: optional boolean or null`

                Defer loading for this member. Must resolve to the same value on every enabled member of the toolset.

              - `enabled: optional boolean or null`

                Whether this member is offered to the model. Default is per member, per the toolset's documentation. A member whose enabled resolves false is withheld from the served schema.

            - `hold_key: optional BetaComputerHoldKeyConfig or null`

              `hold_key`'s config overrides.

              - `defer_loading: optional boolean or null`

                Defer loading for this member. Must resolve to the same value on every enabled member of the toolset.

              - `enabled: optional boolean or null`

                Whether this member is offered to the model. Default is per member, per the toolset's documentation. A member whose enabled resolves false is withheld from the served schema.

            - `key: optional BetaComputerKeyConfig or null`

              `key`'s config overrides.

              - `defer_loading: optional boolean or null`

                Defer loading for this member. Must resolve to the same value on every enabled member of the toolset.

              - `enabled: optional boolean or null`

                Whether this member is offered to the model. Default is per member, per the toolset's documentation. A member whose enabled resolves false is withheld from the served schema.

            - `left_click: optional BetaComputerLeftClickConfig or null`

              `left_click`'s config overrides.

              - `defer_loading: optional boolean or null`

                Defer loading for this member. Must resolve to the same value on every enabled member of the toolset.

              - `enabled: optional boolean or null`

                Whether this member is offered to the model. Default is per member, per the toolset's documentation. A member whose enabled resolves false is withheld from the served schema.

            - `left_click_drag: optional BetaComputerLeftClickDragConfig or null`

              `left_click_drag`'s config overrides.

              - `defer_loading: optional boolean or null`

                Defer loading for this member. Must resolve to the same value on every enabled member of the toolset.

              - `enabled: optional boolean or null`

                Whether this member is offered to the model. Default is per member, per the toolset's documentation. A member whose enabled resolves false is withheld from the served schema.

            - `left_mouse_down: optional BetaComputerLeftMouseDownConfig or null`

              `left_mouse_down`'s config overrides.

              - `defer_loading: optional boolean or null`

                Defer loading for this member. Must resolve to the same value on every enabled member of the toolset.

              - `enabled: optional boolean or null`

                Whether this member is offered to the model. Default is per member, per the toolset's documentation. A member whose enabled resolves false is withheld from the served schema.

            - `left_mouse_up: optional BetaComputerLeftMouseUpConfig or null`

              `left_mouse_up`'s config overrides.

              - `defer_loading: optional boolean or null`

                Defer loading for this member. Must resolve to the same value on every enabled member of the toolset.

              - `enabled: optional boolean or null`

                Whether this member is offered to the model. Default is per member, per the toolset's documentation. A member whose enabled resolves false is withheld from the served schema.

            - `middle_click: optional BetaComputerMiddleClickConfig or null`

              `middle_click`'s config overrides.

              - `defer_loading: optional boolean or null`

                Defer loading for this member. Must resolve to the same value on every enabled member of the toolset.

              - `enabled: optional boolean or null`

                Whether this member is offered to the model. Default is per member, per the toolset's documentation. A member whose enabled resolves false is withheld from the served schema.

            - `mouse_move: optional BetaComputerMouseMoveConfig or null`

              `mouse_move`'s config overrides.

              - `defer_loading: optional boolean or null`

                Defer loading for this member. Must resolve to the same value on every enabled member of the toolset.

              - `enabled: optional boolean or null`

                Whether this member is offered to the model. Default is per member, per the toolset's documentation. A member whose enabled resolves false is withheld from the served schema.

            - `right_click: optional BetaComputerRightClickConfig or null`

              `right_click`'s config overrides.

              - `defer_loading: optional boolean or null`

                Defer loading for this member. Must resolve to the same value on every enabled member of the toolset.

              - `enabled: optional boolean or null`

                Whether this member is offered to the model. Default is per member, per the toolset's documentation. A member whose enabled resolves false is withheld from the served schema.

            - `screenshot: optional BetaComputerScreenshotConfig or null`

              `screenshot`'s config overrides.

              - `defer_loading: optional boolean or null`

                Defer loading for this member. Must resolve to the same value on every enabled member of the toolset.

              - `enabled: optional boolean or null`

                Whether this member is offered to the model. Default is per member, per the toolset's documentation. A member whose enabled resolves false is withheld from the served schema.

            - `scroll: optional BetaComputerScrollConfig or null`

              `scroll`'s config overrides.

              - `defer_loading: optional boolean or null`

                Defer loading for this member. Must resolve to the same value on every enabled member of the toolset.

              - `enabled: optional boolean or null`

                Whether this member is offered to the model. Default is per member, per the toolset's documentation. A member whose enabled resolves false is withheld from the served schema.

            - `triple_click: optional BetaComputerTripleClickConfig or null`

              `triple_click`'s config overrides.

              - `defer_loading: optional boolean or null`

                Defer loading for this member. Must resolve to the same value on every enabled member of the toolset.

              - `enabled: optional boolean or null`

                Whether this member is offered to the model. Default is per member, per the toolset's documentation. A member whose enabled resolves false is withheld from the served schema.

            - `wait: optional BetaComputerWaitConfig or null`

              `wait`'s config overrides.

              - `defer_loading: optional boolean or null`

                Defer loading for this member. Must resolve to the same value on every enabled member of the toolset.

              - `enabled: optional boolean or null`

                Whether this member is offered to the model. Default is per member, per the toolset's documentation. A member whose enabled resolves false is withheld from the served schema.

            - `zoom: optional BetaComputerZoomConfig or null`

              `zoom`'s config overrides.

              - `defer_loading: optional boolean or null`

                Defer loading for this member. Must resolve to the same value on every enabled member of the toolset.

              - `enabled: optional boolean or null`

                Whether this member is offered to the model. Default is per member, per the toolset's documentation. A member whose enabled resolves false is withheld from the served schema.

        - `BetaToolTextEditor20250124 object`

          - `type: "text_editor_20250124"`

          - `name: "str_replace_editor"`

            Name of the tool.

            This is how the tool will be called by the model and in `tool_use` blocks.

          - `allowed_callers: optional array of "direct" or "code_execution_20250825" or "code_execution_20260120" or "code_execution_20260521"`

            - `"direct"`

            - `"code_execution_20250825"`

            - `"code_execution_20260120"`

            - `"code_execution_20260521"`

          - `cache_control: optional BetaCacheControlEphemeral or null`

            Create a cache control breakpoint at this content block.

          - `defer_loading: optional boolean`

            If true, tool will not be included in initial system prompt. Only loaded when returned via tool_reference from tool search.

          - `input_examples: optional array of map[unknown]`

          - `strict: optional boolean`

            When true, guarantees schema validation on tool names and inputs

        - `BetaToolTextEditor20250429 object`

          - `type: "text_editor_20250429"`

          - `name: "str_replace_based_edit_tool"`

            Name of the tool.

            This is how the tool will be called by the model and in `tool_use` blocks.

          - `allowed_callers: optional array of "direct" or "code_execution_20250825" or "code_execution_20260120" or "code_execution_20260521"`

            - `"direct"`

            - `"code_execution_20250825"`

            - `"code_execution_20260120"`

            - `"code_execution_20260521"`

          - `cache_control: optional BetaCacheControlEphemeral or null`

            Create a cache control breakpoint at this content block.

          - `defer_loading: optional boolean`

            If true, tool will not be included in initial system prompt. Only loaded when returned via tool_reference from tool search.

          - `input_examples: optional array of map[unknown]`

          - `strict: optional boolean`

            When true, guarantees schema validation on tool names and inputs

        - `BetaToolTextEditor20250728 object`

          - `type: "text_editor_20250728"`

          - `name: "str_replace_based_edit_tool"`

            Name of the tool.

            This is how the tool will be called by the model and in `tool_use` blocks.

          - `allowed_callers: optional array of "direct" or "code_execution_20250825" or "code_execution_20260120" or "code_execution_20260521"`

            - `"direct"`

            - `"code_execution_20250825"`

            - `"code_execution_20260120"`

            - `"code_execution_20260521"`

          - `cache_control: optional BetaCacheControlEphemeral or null`

            Create a cache control breakpoint at this content block.

          - `defer_loading: optional boolean`

            If true, tool will not be included in initial system prompt. Only loaded when returned via tool_reference from tool search.

          - `input_examples: optional array of map[unknown]`

          - `max_characters: optional number or null`

            Maximum number of characters to display when viewing a file. If not specified, defaults to displaying the full file.

            minimum: 1

          - `strict: optional boolean`

            When true, guarantees schema validation on tool names and inputs

        - `BetaWebSearchTool20250305 object`

          - `type: "web_search_20250305"`

          - `name: "web_search"`

            Name of the tool.

            This is how the tool will be called by the model and in `tool_use` blocks.

          - `allowed_callers: optional array of "direct" or "code_execution_20250825" or "code_execution_20260120" or "code_execution_20260521"`

            - `"direct"`

            - `"code_execution_20250825"`

            - `"code_execution_20260120"`

            - `"code_execution_20260521"`

          - `allowed_domains: optional array of string or null`

            If provided, only these domains will be included in results. Cannot be used alongside `blocked_domains`.

          - `blocked_domains: optional array of string or null`

            If provided, these domains will never appear in results. Cannot be used alongside `allowed_domains`.

          - `cache_control: optional BetaCacheControlEphemeral or null`

            Create a cache control breakpoint at this content block.

          - `defer_loading: optional boolean`

            If true, tool will not be included in initial system prompt. Only loaded when returned via tool_reference from tool search.

          - `max_uses: optional number or null`

            Maximum number of times the tool can be used in the API request.

            minimum: 1

          - `strict: optional boolean`

            When true, guarantees schema validation on tool names and inputs

          - `user_location: optional BetaUserLocation or null`

            Parameters for the user's location. Used to provide more relevant search results.

            - `type: "approximate"`

            - `city: optional string or null`

              The city of the user.

              minLength: 1, maxLength: 255

            - `country: optional string or null`

              The two letter [ISO country code](https://en.wikipedia.org/wiki/ISO_3166-1_alpha-2) of the user.

              minLength: 2, maxLength: 2

            - `region: optional string or null`

              The region of the user.

              minLength: 1, maxLength: 255

            - `timezone: optional string or null`

              The [IANA timezone](https://nodatime.org/TimeZones) of the user.

              minLength: 1, maxLength: 255

        - `BetaWebFetchTool20250910 object`

          - `type: "web_fetch_20250910"`

          - `name: "web_fetch"`

            Name of the tool.

            This is how the tool will be called by the model and in `tool_use` blocks.

          - `allowed_callers: optional array of "direct" or "code_execution_20250825" or "code_execution_20260120" or "code_execution_20260521"`

            - `"direct"`

            - `"code_execution_20250825"`

            - `"code_execution_20260120"`

            - `"code_execution_20260521"`

          - `allowed_domains: optional array of string or null`

            List of domains to allow fetching from

          - `blocked_domains: optional array of string or null`

            List of domains to block fetching from

          - `cache_control: optional BetaCacheControlEphemeral or null`

            Create a cache control breakpoint at this content block.

          - `citations: optional BetaCitationsConfigParam or null`

            Citations configuration for fetched documents. Citations are disabled by default.

            - `enabled: optional boolean`

          - `defer_loading: optional boolean`

            If true, tool will not be included in initial system prompt. Only loaded when returned via tool_reference from tool search.

          - `max_content_tokens: optional number or null`

            Maximum number of tokens used by including web page text content in the context. The limit is approximate and does not apply to binary content such as PDFs.

            minimum: 1

          - `max_uses: optional number or null`

            Maximum number of times the tool can be used in the API request.

            minimum: 1

          - `strict: optional boolean`

            When true, guarantees schema validation on tool names and inputs

          - `url_sources: optional BetaWebFetchURLSources or null`

            Which sources contribute to the set of URLs the tool may fetch. Omitted means every source.

            - `client_tool_results: optional BetaWebFetchURLSourceAll or BetaWebFetchURLSourceNone or BetaWebFetchURLSourceOnly or BetaWebFetchURLSourceExcept`

              Which client tools' results contribute fetchable URLs: "all", "none", or an only or except list of client tool names from tools[].

              - `BetaWebFetchURLSourceAll object`

                The `url_sources` variant under which a source contributes in
                full: every result of the tool filter's source, or all user input.

                - `type: "all"`

              - `BetaWebFetchURLSourceNone object`

                The `url_sources` variant under which a source contributes nothing:
                no result of the tool filter's source, or no user input.

                - `type: "none"`

              - `BetaWebFetchURLSourceOnly object`

                The tool filter variant under which only the named tools' results
                contribute.

                - `type: "only"`

                - `tools: array of BetaWebFetchURLSourceToolReference`

                  - `type: "tool_reference"`

                  - `name: string`

              - `BetaWebFetchURLSourceExcept object`

                The tool filter variant under which every result but the named
                tools' contributes.

                - `type: "except"`

                - `tools: array of BetaWebFetchURLSourceToolReference`

                  - `type: "tool_reference"`

                  - `name: string`

            - `server_tool_results: optional BetaWebFetchURLSourceAll or BetaWebFetchURLSourceNone or BetaWebFetchURLSourceOnly or BetaWebFetchURLSourceExcept`

              Which server tools' results contribute fetchable URLs: "all", "none", or an only or except list of server tool names from tools[]; only web_search and web_fetch results ever contribute.

              - `BetaWebFetchURLSourceAll object`

                The `url_sources` variant under which a source contributes in
                full: every result of the tool filter's source, or all user input.

              - `BetaWebFetchURLSourceNone object`

                The `url_sources` variant under which a source contributes nothing:
                no result of the tool filter's source, or no user input.

              - `BetaWebFetchURLSourceOnly object`

                The tool filter variant under which only the named tools' results
                contribute.

              - `BetaWebFetchURLSourceExcept object`

                The tool filter variant under which every result but the named
                tools' contributes.

            - `user_input: optional BetaWebFetchURLSourceAll or BetaWebFetchURLSourceNone`

              Whether URLs in user messages are fetchable: "all" or "none".

              - `BetaWebFetchURLSourceAll object`

                The `url_sources` variant under which a source contributes in
                full: every result of the tool filter's source, or all user input.

              - `BetaWebFetchURLSourceNone object`

                The `url_sources` variant under which a source contributes nothing:
                no result of the tool filter's source, or no user input.

        - `BetaWebSearchTool20260209 object`

          - `type: "web_search_20260209"`

          - `name: "web_search"`

            Name of the tool.

            This is how the tool will be called by the model and in `tool_use` blocks.

          - `allowed_callers: optional array of "direct" or "code_execution_20250825" or "code_execution_20260120" or "code_execution_20260521"`

            - `"direct"`

            - `"code_execution_20250825"`

            - `"code_execution_20260120"`

            - `"code_execution_20260521"`

          - `allowed_domains: optional array of string or null`

            If provided, only these domains will be included in results. Cannot be used alongside `blocked_domains`.

          - `blocked_domains: optional array of string or null`

            If provided, these domains will never appear in results. Cannot be used alongside `allowed_domains`.

          - `cache_control: optional BetaCacheControlEphemeral or null`

            Create a cache control breakpoint at this content block.

          - `defer_loading: optional boolean`

            If true, tool will not be included in initial system prompt. Only loaded when returned via tool_reference from tool search.

          - `max_uses: optional number or null`

            Maximum number of times the tool can be used in the API request.

            minimum: 1

          - `strict: optional boolean`

            When true, guarantees schema validation on tool names and inputs

          - `user_location: optional BetaUserLocation or null`

            Parameters for the user's location. Used to provide more relevant search results.

        - `BetaWebFetchTool20260209 object`

          - `type: "web_fetch_20260209"`

          - `name: "web_fetch"`

            Name of the tool.

            This is how the tool will be called by the model and in `tool_use` blocks.

          - `allowed_callers: optional array of "direct" or "code_execution_20250825" or "code_execution_20260120" or "code_execution_20260521"`

            - `"direct"`

            - `"code_execution_20250825"`

            - `"code_execution_20260120"`

            - `"code_execution_20260521"`

          - `allowed_domains: optional array of string or null`

            List of domains to allow fetching from

          - `blocked_domains: optional array of string or null`

            List of domains to block fetching from

          - `cache_control: optional BetaCacheControlEphemeral or null`

            Create a cache control breakpoint at this content block.

          - `citations: optional BetaCitationsConfigParam or null`

            Citations configuration for fetched documents. Citations are disabled by default.

          - `defer_loading: optional boolean`

            If true, tool will not be included in initial system prompt. Only loaded when returned via tool_reference from tool search.

          - `max_content_tokens: optional number or null`

            Maximum number of tokens used by including web page text content in the context. The limit is approximate and does not apply to binary content such as PDFs.

            minimum: 1

          - `max_uses: optional number or null`

            Maximum number of times the tool can be used in the API request.

            minimum: 1

          - `strict: optional boolean`

            When true, guarantees schema validation on tool names and inputs

          - `url_sources: optional BetaWebFetchURLSources or null`

            Which sources contribute to the set of URLs the tool may fetch. Omitted means every source.

        - `BetaWebFetchTool20260309 object`

          Web fetch tool with use_cache parameter for bypassing cached content.

          - `type: "web_fetch_20260309"`

          - `name: "web_fetch"`

            Name of the tool.

            This is how the tool will be called by the model and in `tool_use` blocks.

          - `allowed_callers: optional array of "direct" or "code_execution_20250825" or "code_execution_20260120" or "code_execution_20260521"`

            - `"direct"`

            - `"code_execution_20250825"`

            - `"code_execution_20260120"`

            - `"code_execution_20260521"`

          - `allowed_domains: optional array of string or null`

            List of domains to allow fetching from

          - `blocked_domains: optional array of string or null`

            List of domains to block fetching from

          - `cache_control: optional BetaCacheControlEphemeral or null`

            Create a cache control breakpoint at this content block.

          - `citations: optional BetaCitationsConfigParam or null`

            Citations configuration for fetched documents. Citations are disabled by default.

          - `defer_loading: optional boolean`

            If true, tool will not be included in initial system prompt. Only loaded when returned via tool_reference from tool search.

          - `max_content_tokens: optional number or null`

            Maximum number of tokens used by including web page text content in the context. The limit is approximate and does not apply to binary content such as PDFs.

            minimum: 1

          - `max_uses: optional number or null`

            Maximum number of times the tool can be used in the API request.

            minimum: 1

          - `strict: optional boolean`

            When true, guarantees schema validation on tool names and inputs

          - `url_sources: optional BetaWebFetchURLSources or null`

            Which sources contribute to the set of URLs the tool may fetch. Omitted means every source.

          - `use_cache: optional boolean`

            Whether to use cached content. Set to false to bypass the cache and fetch fresh content. Only set to false when the user explicitly requests fresh content or when fetching rapidly-changing sources.

        - `BetaWebSearchTool20260318 object`

          - `type: "web_search_20260318"`

          - `name: "web_search"`

            Name of the tool.

            This is how the tool will be called by the model and in `tool_use` blocks.

          - `allowed_callers: optional array of "direct" or "code_execution_20250825" or "code_execution_20260120" or "code_execution_20260521"`

            - `"direct"`

            - `"code_execution_20250825"`

            - `"code_execution_20260120"`

            - `"code_execution_20260521"`

          - `allowed_domains: optional array of string or null`

            If provided, only these domains will be included in results. Cannot be used alongside `blocked_domains`.

          - `blocked_domains: optional array of string or null`

            If provided, these domains will never appear in results. Cannot be used alongside `allowed_domains`.

          - `cache_control: optional BetaCacheControlEphemeral or null`

            Create a cache control breakpoint at this content block.

          - `defer_loading: optional boolean`

            If true, tool will not be included in initial system prompt. Only loaded when returned via tool_reference from tool search.

          - `max_uses: optional number or null`

            Maximum number of times the tool can be used in the API request.

            minimum: 1

          - `response_inclusion: optional "full" or "excluded"`

            How this tool's result blocks appear in the API response when the result was consumed by a completed code_execution call in the same turn. 'full' returns the complete content (default). 'excluded' drops the nested server_tool_use and result block pair entirely. Results from direct calls, or from code_execution calls that paused before completing, are always returned in full so they can be sent back on the next turn.

            - `"full"`

            - `"excluded"`

          - `strict: optional boolean`

            When true, guarantees schema validation on tool names and inputs

          - `user_location: optional BetaUserLocation or null`

            Parameters for the user's location. Used to provide more relevant search results.

        - `BetaWebFetchTool20260318 object`

          - `type: "web_fetch_20260318"`

          - `name: "web_fetch"`

            Name of the tool.

            This is how the tool will be called by the model and in `tool_use` blocks.

          - `allowed_callers: optional array of "direct" or "code_execution_20250825" or "code_execution_20260120" or "code_execution_20260521"`

            - `"direct"`

            - `"code_execution_20250825"`

            - `"code_execution_20260120"`

            - `"code_execution_20260521"`

          - `allowed_domains: optional array of string or null`

            List of domains to allow fetching from

          - `blocked_domains: optional array of string or null`

            List of domains to block fetching from

          - `cache_control: optional BetaCacheControlEphemeral or null`

            Create a cache control breakpoint at this content block.

          - `citations: optional BetaCitationsConfigParam or null`

            Citations configuration for fetched documents. Citations are disabled by default.

          - `defer_loading: optional boolean`

            If true, tool will not be included in initial system prompt. Only loaded when returned via tool_reference from tool search.

          - `max_content_tokens: optional number or null`

            Maximum number of tokens used by including web page text content in the context. The limit is approximate and does not apply to binary content such as PDFs.

            minimum: 1

          - `max_uses: optional number or null`

            Maximum number of times the tool can be used in the API request.

            minimum: 1

          - `response_inclusion: optional "full" or "excluded"`

            How this tool's result blocks appear in the API response when the result was consumed by a completed code_execution call in the same turn. 'full' returns the complete content (default). 'excluded' drops the nested server_tool_use and result block pair entirely. Results from direct calls, or from code_execution calls that paused before completing, are always returned in full so they can be sent back on the next turn.

            - `"full"`

            - `"excluded"`

          - `strict: optional boolean`

            When true, guarantees schema validation on tool names and inputs

          - `url_sources: optional BetaWebFetchURLSources or null`

            Which sources contribute to the set of URLs the tool may fetch. Omitted means every source.

          - `use_cache: optional boolean`

            Whether to use cached content. Set to false to bypass the cache and fetch fresh content. Only set to false when the user explicitly requests fresh content or when fetching rapidly-changing sources.

        - `BetaAdvisorTool20260301 object`

          - `type: "advisor_20260301"`

          - `model: Model`

            The model that will complete your prompt.

            See [models](https://docs.anthropic.com/en/docs/models-overview) for additional details and options.

            - `"claude-opus-5-6"`

              Powerful intelligence for coding, knowledge work, and long-running agents

            - `"claude-sonnet-5-6"`

              Efficient model for coding and agents

            - `"claude-fable-5-2"`

              Built for the most ambitious work in coding, enterprise workflows, and the sciences

            - `"claude-mythos-5-2"`

              Built for the most demanding cybersecurity and life sciences research, available through verification programs

            - `"claude-haiku-5-5"`

              Fastest model for high-volume, real-time tasks

            - `"claude-sonnet-5-5"`

              Efficient model for coding and agents

            - `"claude-fable-5-1"`

              Frontier intelligence for ambitious tasks across coding, scientific discovery, and enterprise workflows

            - `"claude-opus-5-5"`

              Powerful intelligence for coding, knowledge work, and long-running agents

            - `"claude-mythos-5-1"`

              Our most capable model for cybersecurity and biology research, available through trusted access programs

            - `"claude-sonnet-5"`

              Efficient model for coding and agents

            - `"claude-fable-5"`

              Next generation of intelligence for the hardest knowledge work and coding problems

            - `"claude-mythos-5"`

              Most capable model for cybersecurity and biology research

            - `"claude-opus-5"`

              Powerful intelligence for long-running agents and coding

            - `"claude-opus-4-8"`

              Powerful intelligence for long-running agents and coding

            - `"claude-opus-4-7"`

              Powerful intelligence for long-running agents and coding

            - `"claude-opus-4-6"`

              Powerful intelligence for long-running agents and coding

            - `"claude-sonnet-4-6"`

              Best combination of speed and intelligence

            - `"claude-haiku-4-5"`

            - `"claude-haiku-4-5-20251001"`

            - `"claude-opus-4-5"`

              **Deprecated**: Will reach end-of-life on January 22, 2027. Please migrate to claude-opus-5-5. Visit https://docs.anthropic.com/en/docs/resources/model-deprecations for more information.

              Powerful intelligence for long-running agents and coding

            - `"claude-opus-4-5-20251101"`

              **Deprecated**: Will reach end-of-life on January 22, 2027. Please migrate to claude-opus-5-5. Visit https://docs.anthropic.com/en/docs/resources/model-deprecations for more information.

              Powerful intelligence for long-running agents and coding

            - `string`

          - `name: "advisor"`

            Name of the tool.

            This is how the tool will be called by the model and in `tool_use` blocks.

          - `allowed_callers: optional array of "direct" or "code_execution_20250825" or "code_execution_20260120" or "code_execution_20260521"`

            - `"direct"`

            - `"code_execution_20250825"`

            - `"code_execution_20260120"`

            - `"code_execution_20260521"`

          - `cache_control: optional BetaCacheControlEphemeral or null`

            Create a cache control breakpoint at this content block.

          - `caching: optional BetaCacheControlEphemeral or null`

            Caching for the advisor's own prompt. When set, each advisor call writes a cache entry at the given TTL so subsequent calls in the same conversation read the stable prefix. When omitted, the advisor prompt is not cached.

          - `defer_loading: optional boolean`

            If true, tool will not be included in initial system prompt. Only loaded when returned via tool_reference from tool search.

          - `max_tokens: optional number or null`

            Bounds the advisor's total output (thinking + text) per call. When the advisor hits this cap, the returned advisor_result or advisor_redacted_result block carries stop_reason='max_tokens', and a truncation note is appended to the advice text the worker model sees (inside the encrypted blob in redacted mode). When set, the API also passes the advisor its remaining-token budget, so the advisor shapes its output toward the cap. When omitted, the advisor model's default output cap applies and the API doesn't pass a budget.

            minimum: 1024

          - `max_uses: optional number or null`

            Maximum number of times the tool can be used in the API request.

            minimum: 1

          - `strict: optional boolean`

            When true, guarantees schema validation on tool names and inputs

        - `BetaToolSearchToolBM25_20251119 object`

          - `type: "tool_search_tool_bm25_20251119" or "tool_search_tool_bm25"`

            - `"tool_search_tool_bm25_20251119"`

            - `"tool_search_tool_bm25"`

          - `name: "tool_search_tool_bm25"`

            Name of the tool.

            This is how the tool will be called by the model and in `tool_use` blocks.

          - `allowed_callers: optional array of "direct" or "code_execution_20250825" or "code_execution_20260120" or "code_execution_20260521"`

            - `"direct"`

            - `"code_execution_20250825"`

            - `"code_execution_20260120"`

            - `"code_execution_20260521"`

          - `cache_control: optional BetaCacheControlEphemeral or null`

            Create a cache control breakpoint at this content block.

          - `defer_loading: optional boolean`

            If true, tool will not be included in initial system prompt. Only loaded when returned via tool_reference from tool search.

          - `strict: optional boolean`

            When true, guarantees schema validation on tool names and inputs

        - `BetaToolSearchToolRegex20251119 object`

          - `type: "tool_search_tool_regex_20251119" or "tool_search_tool_regex"`

            - `"tool_search_tool_regex_20251119"`

            - `"tool_search_tool_regex"`

          - `name: "tool_search_tool_regex"`

            Name of the tool.

            This is how the tool will be called by the model and in `tool_use` blocks.

          - `allowed_callers: optional array of "direct" or "code_execution_20250825" or "code_execution_20260120" or "code_execution_20260521"`

            - `"direct"`

            - `"code_execution_20250825"`

            - `"code_execution_20260120"`

            - `"code_execution_20260521"`

          - `cache_control: optional BetaCacheControlEphemeral or null`

            Create a cache control breakpoint at this content block.

          - `defer_loading: optional boolean`

            If true, tool will not be included in initial system prompt. Only loaded when returned via tool_reference from tool search.

          - `strict: optional boolean`

            When true, guarantees schema validation on tool names and inputs

        - `BetaMCPToolset object`

          Configuration for a group of tools from an MCP server.

          Allows configuring enabled status and defer_loading for all tools
          from an MCP server, with optional per-tool overrides.

          - `type: "mcp_toolset"`

          - `mcp_server_name: string`

            Name of the MCP server to configure tools for

            minLength: 1, maxLength: 255

          - `cache_control: optional BetaCacheControlEphemeral or null`

            Create a cache control breakpoint at this content block.

          - `configs: optional map[BetaMCPToolConfig] or null`

            Configuration overrides for specific tools, keyed by tool name

            - `defer_loading: optional boolean`

            - `enabled: optional boolean`

          - `default_config: optional BetaMCPToolDefaultConfig`

            Default configuration applied to all tools from this server

            - `defer_loading: optional boolean`

            - `enabled: optional boolean`

          - `tools: optional array of BetaMCPToolParam or null`

            The server's tool listing, pinned: when present, the server is not asked for its tools before sampling and exactly these entries, with `default_config` and `configs` applied, are the toolset's tools. Copy it from the `mcp_tool_listing` block of an earlier response.

            - `input_schema: map[unknown]`

              The tool's input schema as the MCP server lists it, verbatim.

            - `name: string`

              The tool's name as the MCP server lists it (not prefixed with the server name).

              minLength: 1

            - `description: optional string or null`

              The tool's description as the MCP server lists it.

        - `BetaWaitTool20261101 object`

          The tool that the model calls when it has nothing to do until a running
          tool call has a result.

          Declare it from the first request of a conversation, so that `tools` does not
          change midway. A request must declare it once `messages` holds a `tool_result`
          whose `status` is `running`, or a later result for the same call.

          The API does not wait. After a `wait` call, send your next request when a
          result is ready, or when any `timeout_seconds` in the `wait` call's input or
          your `max_wait_seconds` has passed. In that request, answer the `wait` call
          with a `tool_result` of its own, and send each ready result as a `tool_result`
          with the `tool_use_id` of the call that it belongs to.

          - `type: "wait_20261101"`

          - `name: "wait"`

            Name of the tool.

            This is how the tool will be called by the model and in `tool_use` blocks.

          - `cache_control: optional BetaCacheControlEphemeral or null`

            Create a cache control breakpoint at this content block.

          - `max_wait_seconds: optional number`

            The longest that one wait may last, in seconds. The model is told this limit. The API does not enforce it, so your code must end the wait.

            minimum: 1, maximum: 86400

  - `cache_control: optional BetaCacheControlEphemeral or null`

    Create a cache control breakpoint at this content block.

### Beta Request Tool Removal Block

- `BetaRequestToolRemovalBlock object`

  Mid-conversation directive to withdraw a tool.

  `tool` references a tool (or MCP toolset) by name: one declared in the
  request's `tools` or defined earlier in `messages`. It is no longer
  offered to the model from this point in the conversation onward.

  - `type: "tool_removal"`

  - `tool: BetaToolChangeToolReference or BetaToolChangeMCPToolReference or BetaToolChangeMCPToolsetReference`

    - `BetaToolChangeToolReference object`

      Reference to a single tool, by the name the model uses to call it: a
      tool declared in `tools` or defined by an earlier `tool_addition`
      block. Does not accept the composed `{server}_{name}` form the server
      assigns to MCP-resolved tools; use `mcp_tool_reference` or
      `mcp_toolset_reference` for those.

      - `type: "tool_reference"`

      - `name: string`

        pattern: ^[a-zA-Z0-9_-]{1,128}$

    - `BetaToolChangeMCPToolReference object`

      Reference to a single MCP tool by its server and remote name; the
      same `server_name`/`name` pair `mcp_tool_use` carries.

      - `type: "mcp_tool_reference"`

      - `name: string`

      - `server_name: string`

    - `BetaToolChangeMCPToolsetReference object`

      Reference to every tool in the named MCP server's toolset.

      - `type: "mcp_toolset_reference"`

      - `server_name: string`

  - `cache_control: optional BetaCacheControlEphemeral or null`

    Create a cache control breakpoint at this content block.

    - `type: "ephemeral"`

    - `ttl: optional "5m" or "1h"`

      The time-to-live for the cache control breakpoint.

      This may be one the following values:

      - `5m`: 5 minutes
      - `1h`: 1 hour

      Defaults to `5m`. See [prompt caching pricing](https://platform.claude.com/docs/en/build-with-claude/prompt-caching?sdk=http) for details.

      - `"5m"`

      - `"1h"`

### Beta Response Tool

- `BetaResponseTool object`

  A custom tool definition, as sent.

  - `type: optional "custom" or null`

  - `input_schema: BetaResponseToolInputSchema`

    [JSON schema](https://json-schema.org/draft/2020-12) for this tool's input.

    This defines the shape of the `input` that your tool accepts and that the model will produce.

    - `type: "object"`

    - `properties: optional map[unknown] or null`

    - `required: optional array of string or null`

  - `name: string`

    Name of the tool.

    This is how the tool will be called by the model and in `tool_use` blocks.

    minLength: 1, maxLength: 128, pattern: ^[a-zA-Z0-9_-]{1,128}$

  - `allowed_callers: optional array of "direct" or "code_execution_20250825" or "code_execution_20260120" or "code_execution_20260521"`

    - `"direct"`

    - `"code_execution_20250825"`

    - `"code_execution_20260120"`

    - `"code_execution_20260521"`

  - `defer_loading: optional boolean`

    If true, tool will not be included in initial system prompt. Only loaded when returned via tool_reference from tool search.

  - `description: optional string`

    Description of what this tool does.

    Tool descriptions should be as detailed as possible. The more information that the model has about what the tool is and how to use it, the better it will perform. You can use natural language descriptions to reinforce important aspects of the tool input JSON schema.

  - `eager_input_streaming: optional boolean or null`

    Enable eager input streaming for this tool. When true, tool input parameters will be streamed incrementally as they are generated, and types will be inferred on-the-fly rather than buffering the full JSON output. When false, streaming is disabled for this tool even if the fine-grained-tool-streaming beta is active. When null (default), uses the default behavior based on beta headers.

  - `input_examples: optional array of map[unknown]`

  - `strict: optional boolean`

    When true, guarantees schema validation on tool names and inputs

### Beta Response Tool Addition Block

- `BetaResponseToolAdditionBlock object`

  An entry of a `compaction` block's `tool_changes`: a tool the
  compacted range made available, as a reference to a `tools` entry or
  MCP toolset, or as the tool definition in effect at the end of the
  range, by value. Send it back unchanged.

  - `type: "tool_addition"`

    default: tool_addition

  - `tool: BetaResponseToolChangeToolReference or BetaResponseToolChangeMCPToolReference or BetaResponseToolChangeMCPToolsetReference or BetaToolChangeToolDefinition`

    The tool made available: a reference to a `tools` entry or MCP toolset, or a `tool_definition` carrying the definition by value.

    - `BetaResponseToolChangeToolReference object`

      Reference to a single tool, by the name the model uses to call it, as
      a `compaction` block's `tool_changes` entry reports it: a tool
      declared in `tools` or defined by an earlier `tool_addition` block.
      Send it back unchanged with the block.

      - `type: "tool_reference"`

        default: tool_reference

      - `name: string`

    - `BetaResponseToolChangeMCPToolReference object`

      Reference to a single MCP tool, by its server and its name on that
      server, as a `compaction` block's `tool_changes` entry reports it.
      Send it back unchanged with the block.

      - `type: "mcp_tool_reference"`

        default: mcp_tool_reference

      - `name: string`

      - `server_name: string`

    - `BetaResponseToolChangeMCPToolsetReference object`

      Reference to every tool in the named MCP server's toolset, as a
      `compaction` block's `tool_changes` entry reports it. Send it back
      unchanged with the block.

      - `type: "mcp_toolset_reference"`

        default: mcp_toolset_reference

      - `server_name: string`

    - `BetaToolChangeToolDefinition object`

      A tool defined by value, as a `compaction` block's `tool_changes` entry
      reports it: `definition` is the tool's definition as it was sent, in the
      form of a `tools` entry, without `cache_control`. Send it back unchanged
      with the block.

      - `type: "tool_definition"`

        default: tool_definition

      - `definition: BetaResponseToolUnion`

        - `BetaResponseTool object`

          A custom tool definition, as sent.

          - `type: optional "custom" or null`

          - `input_schema: BetaResponseToolInputSchema`

            [JSON schema](https://json-schema.org/draft/2020-12) for this tool's input.

            This defines the shape of the `input` that your tool accepts and that the model will produce.

            - `type: "object"`

            - `properties: optional map[unknown] or null`

            - `required: optional array of string or null`

          - `name: string`

            Name of the tool.

            This is how the tool will be called by the model and in `tool_use` blocks.

            minLength: 1, maxLength: 128, pattern: ^[a-zA-Z0-9_-]{1,128}$

          - `allowed_callers: optional array of "direct" or "code_execution_20250825" or "code_execution_20260120" or "code_execution_20260521"`

            - `"direct"`

            - `"code_execution_20250825"`

            - `"code_execution_20260120"`

            - `"code_execution_20260521"`

          - `defer_loading: optional boolean`

            If true, tool will not be included in initial system prompt. Only loaded when returned via tool_reference from tool search.

          - `description: optional string`

            Description of what this tool does.

            Tool descriptions should be as detailed as possible. The more information that the model has about what the tool is and how to use it, the better it will perform. You can use natural language descriptions to reinforce important aspects of the tool input JSON schema.

          - `eager_input_streaming: optional boolean or null`

            Enable eager input streaming for this tool. When true, tool input parameters will be streamed incrementally as they are generated, and types will be inferred on-the-fly rather than buffering the full JSON output. When false, streaming is disabled for this tool even if the fine-grained-tool-streaming beta is active. When null (default), uses the default behavior based on beta headers.

          - `input_examples: optional array of map[unknown]`

          - `strict: optional boolean`

            When true, guarantees schema validation on tool names and inputs

        - `BetaToolBash20241022 object`

          - `type: "bash_20241022"`

          - `name: "bash"`

            Name of the tool.

            This is how the tool will be called by the model and in `tool_use` blocks.

          - `allowed_callers: optional array of "direct" or "code_execution_20250825" or "code_execution_20260120" or "code_execution_20260521"`

            - `"direct"`

            - `"code_execution_20250825"`

            - `"code_execution_20260120"`

            - `"code_execution_20260521"`

          - `cache_control: optional BetaCacheControlEphemeral or null`

            Create a cache control breakpoint at this content block.

            - `type: "ephemeral"`

            - `ttl: optional "5m" or "1h"`

              The time-to-live for the cache control breakpoint.

              This may be one the following values:

              - `5m`: 5 minutes
              - `1h`: 1 hour

              Defaults to `5m`. See [prompt caching pricing](https://platform.claude.com/docs/en/build-with-claude/prompt-caching?sdk=http) for details.

              - `"5m"`

              - `"1h"`

          - `defer_loading: optional boolean`

            If true, tool will not be included in initial system prompt. Only loaded when returned via tool_reference from tool search.

          - `input_examples: optional array of map[unknown]`

          - `strict: optional boolean`

            When true, guarantees schema validation on tool names and inputs

        - `BetaToolBash20250124 object`

          - `type: "bash_20250124"`

          - `name: "bash"`

            Name of the tool.

            This is how the tool will be called by the model and in `tool_use` blocks.

          - `allowed_callers: optional array of "direct" or "code_execution_20250825" or "code_execution_20260120" or "code_execution_20260521"`

            - `"direct"`

            - `"code_execution_20250825"`

            - `"code_execution_20260120"`

            - `"code_execution_20260521"`

          - `cache_control: optional BetaCacheControlEphemeral or null`

            Create a cache control breakpoint at this content block.

          - `defer_loading: optional boolean`

            If true, tool will not be included in initial system prompt. Only loaded when returned via tool_reference from tool search.

          - `input_examples: optional array of map[unknown]`

          - `strict: optional boolean`

            When true, guarantees schema validation on tool names and inputs

        - `BetaCodeExecutionTool20250522 object`

          - `type: "code_execution_20250522"`

          - `name: "code_execution"`

            Name of the tool.

            This is how the tool will be called by the model and in `tool_use` blocks.

          - `allowed_callers: optional array of "direct" or "code_execution_20250825" or "code_execution_20260120" or "code_execution_20260521"`

            - `"direct"`

            - `"code_execution_20250825"`

            - `"code_execution_20260120"`

            - `"code_execution_20260521"`

          - `cache_control: optional BetaCacheControlEphemeral or null`

            Create a cache control breakpoint at this content block.

          - `defer_loading: optional boolean`

            If true, tool will not be included in initial system prompt. Only loaded when returned via tool_reference from tool search.

          - `strict: optional boolean`

            When true, guarantees schema validation on tool names and inputs

        - `BetaCodeExecutionTool20250825 object`

          - `type: "code_execution_20250825"`

          - `name: "code_execution"`

            Name of the tool.

            This is how the tool will be called by the model and in `tool_use` blocks.

          - `allowed_callers: optional array of "direct" or "code_execution_20250825" or "code_execution_20260120" or "code_execution_20260521"`

            - `"direct"`

            - `"code_execution_20250825"`

            - `"code_execution_20260120"`

            - `"code_execution_20260521"`

          - `cache_control: optional BetaCacheControlEphemeral or null`

            Create a cache control breakpoint at this content block.

          - `defer_loading: optional boolean`

            If true, tool will not be included in initial system prompt. Only loaded when returned via tool_reference from tool search.

          - `strict: optional boolean`

            When true, guarantees schema validation on tool names and inputs

        - `BetaCodeExecutionTool20260120 object`

          A `tools` entry for the code execution tool, version `code_execution_20260120`. It adds REPL state persistence to version `code_execution_20250825`.

          REPL state persistence applies with programmatic tool calling. With it, the Python interpreter state, such as variable bindings, persists across requests that reuse the container.

          See the [code execution tool guide](https://platform.claude.com/docs/en/agents-and-tools/tool-use/code-execution-tool?sdk=http#tool-versions) to learn what each tool version adds.

          - `type: "code_execution_20260120"`

          - `name: "code_execution"`

            Name of the tool.

            This is how the tool will be called by the model and in `tool_use` blocks.

          - `allowed_callers: optional array of "direct" or "code_execution_20250825" or "code_execution_20260120" or "code_execution_20260521"`

            - `"direct"`

            - `"code_execution_20250825"`

            - `"code_execution_20260120"`

            - `"code_execution_20260521"`

          - `cache_control: optional BetaCacheControlEphemeral or null`

            Create a cache control breakpoint at this content block.

          - `defer_loading: optional boolean`

            If true, tool will not be included in initial system prompt. Only loaded when returned via tool_reference from tool search.

          - `strict: optional boolean`

            When true, guarantees schema validation on tool names and inputs

        - `BetaCodeExecutionTool20260521 object`

          Code execution tool with REPL state persistence.

          - `type: "code_execution_20260521"`

          - `name: "code_execution"`

            Name of the tool.

            This is how the tool will be called by the model and in `tool_use` blocks.

          - `allowed_callers: optional array of "direct" or "code_execution_20250825" or "code_execution_20260120" or "code_execution_20260521"`

            - `"direct"`

            - `"code_execution_20250825"`

            - `"code_execution_20260120"`

            - `"code_execution_20260521"`

          - `cache_control: optional BetaCacheControlEphemeral or null`

            Create a cache control breakpoint at this content block.

          - `defer_loading: optional boolean`

            If true, tool will not be included in initial system prompt. Only loaded when returned via tool_reference from tool search.

          - `strict: optional boolean`

            When true, guarantees schema validation on tool names and inputs

        - `BetaBrowserToolset20260801 object`

          The browser toolset: a single `tools[]` entry (carrying no
          `name`) that declares the browser tool family. The model is served
          the family's tool with any members disabled via `configs` removed
          from its schema.

          - `type: "browser_toolset_20260801"`

          - `cache_control: optional BetaCacheControlEphemeral or null`

            Create a cache control breakpoint at this content block.

          - `configs: optional BetaBrowserToolsetConfigs or null`

            Sparse per-member overrides, keyed by member name. Absent, null, and {} are equivalent; a member's defaults apply wherever its key is absent.

            - `type: optional BetaBrowserTypeConfig or null`

              `type`'s config overrides.

              - `defer_loading: optional boolean or null`

                Defer loading for this member. Must resolve to the same value on every enabled member of the toolset.

              - `enabled: optional boolean or null`

                Whether this member is offered to the model. Default is per member, per the toolset's documentation. A member whose enabled resolves false is withheld from the served schema.

            - `close_tab: optional BetaBrowserCloseTabConfig or null`

              `close_tab`'s config overrides.

              - `defer_loading: optional boolean or null`

                Defer loading for this member. Must resolve to the same value on every enabled member of the toolset.

              - `enabled: optional boolean or null`

                Whether this member is offered to the model. Default is per member, per the toolset's documentation. A member whose enabled resolves false is withheld from the served schema.

            - `double_click: optional BetaBrowserDoubleClickConfig or null`

              `double_click`'s config overrides.

              - `defer_loading: optional boolean or null`

                Defer loading for this member. Must resolve to the same value on every enabled member of the toolset.

              - `enabled: optional boolean or null`

                Whether this member is offered to the model. Default is per member, per the toolset's documentation. A member whose enabled resolves false is withheld from the served schema.

            - `file_upload: optional BetaBrowserFileUploadConfig or null`

              `file_upload`'s config overrides.

              - `defer_loading: optional boolean or null`

                Defer loading for this member. Must resolve to the same value on every enabled member of the toolset.

              - `enabled: optional boolean or null`

                Whether this member is offered to the model. Default is per member, per the toolset's documentation. A member whose enabled resolves false is withheld from the served schema.

            - `find: optional BetaBrowserFindConfig or null`

              `find`'s config overrides.

              - `defer_loading: optional boolean or null`

                Defer loading for this member. Must resolve to the same value on every enabled member of the toolset.

              - `enabled: optional boolean or null`

                Whether this member is offered to the model. Default is per member, per the toolset's documentation. A member whose enabled resolves false is withheld from the served schema.

            - `form_input: optional BetaBrowserFormInputConfig or null`

              `form_input`'s config overrides.

              - `defer_loading: optional boolean or null`

                Defer loading for this member. Must resolve to the same value on every enabled member of the toolset.

              - `enabled: optional boolean or null`

                Whether this member is offered to the model. Default is per member, per the toolset's documentation. A member whose enabled resolves false is withheld from the served schema.

            - `get_page_text: optional BetaBrowserGetPageTextConfig or null`

              `get_page_text`'s config overrides.

              - `defer_loading: optional boolean or null`

                Defer loading for this member. Must resolve to the same value on every enabled member of the toolset.

              - `enabled: optional boolean or null`

                Whether this member is offered to the model. Default is per member, per the toolset's documentation. A member whose enabled resolves false is withheld from the served schema.

            - `hold_key: optional BetaBrowserHoldKeyConfig or null`

              `hold_key`'s config overrides.

              - `defer_loading: optional boolean or null`

                Defer loading for this member. Must resolve to the same value on every enabled member of the toolset.

              - `enabled: optional boolean or null`

                Whether this member is offered to the model. Default is per member, per the toolset's documentation. A member whose enabled resolves false is withheld from the served schema.

            - `hover: optional BetaBrowserHoverConfig or null`

              `hover`'s config overrides.

              - `defer_loading: optional boolean or null`

                Defer loading for this member. Must resolve to the same value on every enabled member of the toolset.

              - `enabled: optional boolean or null`

                Whether this member is offered to the model. Default is per member, per the toolset's documentation. A member whose enabled resolves false is withheld from the served schema.

            - `javascript_exec: optional BetaBrowserJavaScriptExecConfig or null`

              `javascript_exec`'s config overrides.

              - `defer_loading: optional boolean or null`

                Defer loading for this member. Must resolve to the same value on every enabled member of the toolset.

              - `enabled: optional boolean or null`

                Whether this member is offered to the model. Default is per member, per the toolset's documentation. A member whose enabled resolves false is withheld from the served schema.

            - `key: optional BetaBrowserKeyConfig or null`

              `key`'s config overrides.

              - `defer_loading: optional boolean or null`

                Defer loading for this member. Must resolve to the same value on every enabled member of the toolset.

              - `enabled: optional boolean or null`

                Whether this member is offered to the model. Default is per member, per the toolset's documentation. A member whose enabled resolves false is withheld from the served schema.

            - `left_click: optional BetaBrowserLeftClickConfig or null`

              `left_click`'s config overrides.

              - `defer_loading: optional boolean or null`

                Defer loading for this member. Must resolve to the same value on every enabled member of the toolset.

              - `enabled: optional boolean or null`

                Whether this member is offered to the model. Default is per member, per the toolset's documentation. A member whose enabled resolves false is withheld from the served schema.

            - `left_click_drag: optional BetaBrowserLeftClickDragConfig or null`

              `left_click_drag`'s config overrides.

              - `defer_loading: optional boolean or null`

                Defer loading for this member. Must resolve to the same value on every enabled member of the toolset.

              - `enabled: optional boolean or null`

                Whether this member is offered to the model. Default is per member, per the toolset's documentation. A member whose enabled resolves false is withheld from the served schema.

            - `left_mouse_down: optional BetaBrowserLeftMouseDownConfig or null`

              `left_mouse_down`'s config overrides.

              - `defer_loading: optional boolean or null`

                Defer loading for this member. Must resolve to the same value on every enabled member of the toolset.

              - `enabled: optional boolean or null`

                Whether this member is offered to the model. Default is per member, per the toolset's documentation. A member whose enabled resolves false is withheld from the served schema.

            - `left_mouse_up: optional BetaBrowserLeftMouseUpConfig or null`

              `left_mouse_up`'s config overrides.

              - `defer_loading: optional boolean or null`

                Defer loading for this member. Must resolve to the same value on every enabled member of the toolset.

              - `enabled: optional boolean or null`

                Whether this member is offered to the model. Default is per member, per the toolset's documentation. A member whose enabled resolves false is withheld from the served schema.

            - `list_tabs: optional BetaBrowserListTabsConfig or null`

              `list_tabs`'s config overrides.

              - `defer_loading: optional boolean or null`

                Defer loading for this member. Must resolve to the same value on every enabled member of the toolset.

              - `enabled: optional boolean or null`

                Whether this member is offered to the model. Default is per member, per the toolset's documentation. A member whose enabled resolves false is withheld from the served schema.

            - `middle_click: optional BetaBrowserMiddleClickConfig or null`

              `middle_click`'s config overrides.

              - `defer_loading: optional boolean or null`

                Defer loading for this member. Must resolve to the same value on every enabled member of the toolset.

              - `enabled: optional boolean or null`

                Whether this member is offered to the model. Default is per member, per the toolset's documentation. A member whose enabled resolves false is withheld from the served schema.

            - `mouse_move: optional BetaBrowserMouseMoveConfig or null`

              `mouse_move`'s config overrides.

              - `defer_loading: optional boolean or null`

                Defer loading for this member. Must resolve to the same value on every enabled member of the toolset.

              - `enabled: optional boolean or null`

                Whether this member is offered to the model. Default is per member, per the toolset's documentation. A member whose enabled resolves false is withheld from the served schema.

            - `navigate: optional BetaBrowserNavigateConfig or null`

              `navigate`'s config overrides.

              - `defer_loading: optional boolean or null`

                Defer loading for this member. Must resolve to the same value on every enabled member of the toolset.

              - `enabled: optional boolean or null`

                Whether this member is offered to the model. Default is per member, per the toolset's documentation. A member whose enabled resolves false is withheld from the served schema.

            - `new_tab: optional BetaBrowserNewTabConfig or null`

              `new_tab`'s config overrides.

              - `defer_loading: optional boolean or null`

                Defer loading for this member. Must resolve to the same value on every enabled member of the toolset.

              - `enabled: optional boolean or null`

                Whether this member is offered to the model. Default is per member, per the toolset's documentation. A member whose enabled resolves false is withheld from the served schema.

            - `read_console: optional BetaBrowserReadConsoleConfig or null`

              `read_console`'s config overrides.

              - `defer_loading: optional boolean or null`

                Defer loading for this member. Must resolve to the same value on every enabled member of the toolset.

              - `enabled: optional boolean or null`

                Whether this member is offered to the model. Default is per member, per the toolset's documentation. A member whose enabled resolves false is withheld from the served schema.

            - `read_network: optional BetaBrowserReadNetworkConfig or null`

              `read_network`'s config overrides.

              - `defer_loading: optional boolean or null`

                Defer loading for this member. Must resolve to the same value on every enabled member of the toolset.

              - `enabled: optional boolean or null`

                Whether this member is offered to the model. Default is per member, per the toolset's documentation. A member whose enabled resolves false is withheld from the served schema.

            - `read_page: optional BetaBrowserReadPageConfig or null`

              `read_page`'s config overrides.

              - `defer_loading: optional boolean or null`

                Defer loading for this member. Must resolve to the same value on every enabled member of the toolset.

              - `enabled: optional boolean or null`

                Whether this member is offered to the model. Default is per member, per the toolset's documentation. A member whose enabled resolves false is withheld from the served schema.

            - `right_click: optional BetaBrowserRightClickConfig or null`

              `right_click`'s config overrides.

              - `defer_loading: optional boolean or null`

                Defer loading for this member. Must resolve to the same value on every enabled member of the toolset.

              - `enabled: optional boolean or null`

                Whether this member is offered to the model. Default is per member, per the toolset's documentation. A member whose enabled resolves false is withheld from the served schema.

            - `screenshot: optional BetaBrowserScreenshotConfig or null`

              `screenshot`'s config overrides.

              - `defer_loading: optional boolean or null`

                Defer loading for this member. Must resolve to the same value on every enabled member of the toolset.

              - `enabled: optional boolean or null`

                Whether this member is offered to the model. Default is per member, per the toolset's documentation. A member whose enabled resolves false is withheld from the served schema.

            - `scroll: optional BetaBrowserScrollConfig or null`

              `scroll`'s config overrides.

              - `defer_loading: optional boolean or null`

                Defer loading for this member. Must resolve to the same value on every enabled member of the toolset.

              - `enabled: optional boolean or null`

                Whether this member is offered to the model. Default is per member, per the toolset's documentation. A member whose enabled resolves false is withheld from the served schema.

            - `scroll_to: optional BetaBrowserScrollToConfig or null`

              `scroll_to`'s config overrides.

              - `defer_loading: optional boolean or null`

                Defer loading for this member. Must resolve to the same value on every enabled member of the toolset.

              - `enabled: optional boolean or null`

                Whether this member is offered to the model. Default is per member, per the toolset's documentation. A member whose enabled resolves false is withheld from the served schema.

            - `switch_tab: optional BetaBrowserSwitchTabConfig or null`

              `switch_tab`'s config overrides.

              - `defer_loading: optional boolean or null`

                Defer loading for this member. Must resolve to the same value on every enabled member of the toolset.

              - `enabled: optional boolean or null`

                Whether this member is offered to the model. Default is per member, per the toolset's documentation. A member whose enabled resolves false is withheld from the served schema.

            - `triple_click: optional BetaBrowserTripleClickConfig or null`

              `triple_click`'s config overrides.

              - `defer_loading: optional boolean or null`

                Defer loading for this member. Must resolve to the same value on every enabled member of the toolset.

              - `enabled: optional boolean or null`

                Whether this member is offered to the model. Default is per member, per the toolset's documentation. A member whose enabled resolves false is withheld from the served schema.

            - `wait: optional BetaBrowserWaitConfig or null`

              `wait`'s config overrides.

              - `defer_loading: optional boolean or null`

                Defer loading for this member. Must resolve to the same value on every enabled member of the toolset.

              - `enabled: optional boolean or null`

                Whether this member is offered to the model. Default is per member, per the toolset's documentation. A member whose enabled resolves false is withheld from the served schema.

            - `zoom: optional BetaBrowserZoomConfig or null`

              `zoom`'s config overrides.

              - `defer_loading: optional boolean or null`

                Defer loading for this member. Must resolve to the same value on every enabled member of the toolset.

              - `enabled: optional boolean or null`

                Whether this member is offered to the model. Default is per member, per the toolset's documentation. A member whose enabled resolves false is withheld from the served schema.

        - `BetaToolComputerUse20241022 object`

          - `type: "computer_20241022"`

          - `display_height_px: number`

            The height of the display in pixels.

            minimum: 1

          - `display_width_px: number`

            The width of the display in pixels.

            minimum: 1

          - `name: "computer"`

            Name of the tool.

            This is how the tool will be called by the model and in `tool_use` blocks.

          - `allowed_callers: optional array of "direct" or "code_execution_20250825" or "code_execution_20260120" or "code_execution_20260521"`

            - `"direct"`

            - `"code_execution_20250825"`

            - `"code_execution_20260120"`

            - `"code_execution_20260521"`

          - `cache_control: optional BetaCacheControlEphemeral or null`

            Create a cache control breakpoint at this content block.

          - `defer_loading: optional boolean`

            If true, tool will not be included in initial system prompt. Only loaded when returned via tool_reference from tool search.

          - `display_number: optional number or null`

            The X11 display number (e.g. 0, 1) for the display.

            minimum: 0

          - `input_examples: optional array of map[unknown]`

          - `strict: optional boolean`

            When true, guarantees schema validation on tool names and inputs

        - `BetaMemoryTool20250818 object`

          - `type: "memory_20250818"`

          - `name: "memory"`

            Name of the tool.

            This is how the tool will be called by the model and in `tool_use` blocks.

          - `allowed_callers: optional array of "direct" or "code_execution_20250825" or "code_execution_20260120" or "code_execution_20260521"`

            - `"direct"`

            - `"code_execution_20250825"`

            - `"code_execution_20260120"`

            - `"code_execution_20260521"`

          - `cache_control: optional BetaCacheControlEphemeral or null`

            Create a cache control breakpoint at this content block.

          - `defer_loading: optional boolean`

            If true, tool will not be included in initial system prompt. Only loaded when returned via tool_reference from tool search.

          - `input_examples: optional array of map[unknown]`

          - `strict: optional boolean`

            When true, guarantees schema validation on tool names and inputs

        - `BetaToolComputerUse20250124 object`

          - `type: "computer_20250124"`

          - `display_height_px: number`

            The height of the display in pixels.

            minimum: 1

          - `display_width_px: number`

            The width of the display in pixels.

            minimum: 1

          - `name: "computer"`

            Name of the tool.

            This is how the tool will be called by the model and in `tool_use` blocks.

          - `allowed_callers: optional array of "direct" or "code_execution_20250825" or "code_execution_20260120" or "code_execution_20260521"`

            - `"direct"`

            - `"code_execution_20250825"`

            - `"code_execution_20260120"`

            - `"code_execution_20260521"`

          - `cache_control: optional BetaCacheControlEphemeral or null`

            Create a cache control breakpoint at this content block.

          - `defer_loading: optional boolean`

            If true, tool will not be included in initial system prompt. Only loaded when returned via tool_reference from tool search.

          - `display_number: optional number or null`

            The X11 display number (e.g. 0, 1) for the display.

            minimum: 0

          - `input_examples: optional array of map[unknown]`

          - `strict: optional boolean`

            When true, guarantees schema validation on tool names and inputs

        - `BetaToolTextEditor20241022 object`

          - `type: "text_editor_20241022"`

          - `name: "str_replace_editor"`

            Name of the tool.

            This is how the tool will be called by the model and in `tool_use` blocks.

          - `allowed_callers: optional array of "direct" or "code_execution_20250825" or "code_execution_20260120" or "code_execution_20260521"`

            - `"direct"`

            - `"code_execution_20250825"`

            - `"code_execution_20260120"`

            - `"code_execution_20260521"`

          - `cache_control: optional BetaCacheControlEphemeral or null`

            Create a cache control breakpoint at this content block.

          - `defer_loading: optional boolean`

            If true, tool will not be included in initial system prompt. Only loaded when returned via tool_reference from tool search.

          - `input_examples: optional array of map[unknown]`

          - `strict: optional boolean`

            When true, guarantees schema validation on tool names and inputs

        - `BetaToolComputerUse20251124 object`

          - `type: "computer_20251124"`

          - `display_height_px: number`

            The height of the display in pixels.

            minimum: 1

          - `display_width_px: number`

            The width of the display in pixels.

            minimum: 1

          - `name: "computer"`

            Name of the tool.

            This is how the tool will be called by the model and in `tool_use` blocks.

          - `allowed_callers: optional array of "direct" or "code_execution_20250825" or "code_execution_20260120" or "code_execution_20260521"`

            - `"direct"`

            - `"code_execution_20250825"`

            - `"code_execution_20260120"`

            - `"code_execution_20260521"`

          - `cache_control: optional BetaCacheControlEphemeral or null`

            Create a cache control breakpoint at this content block.

          - `defer_loading: optional boolean`

            If true, tool will not be included in initial system prompt. Only loaded when returned via tool_reference from tool search.

          - `display_number: optional number or null`

            The X11 display number (e.g. 0, 1) for the display.

            minimum: 0

          - `enable_zoom: optional boolean`

            Whether to enable an action to take a zoomed-in screenshot of the screen.

          - `input_examples: optional array of map[unknown]`

          - `strict: optional boolean`

            When true, guarantees schema validation on tool names and inputs

        - `BetaComputerToolset20260801 object`

          The computer toolset: a single `tools[]` entry (carrying no
          `name`) that declares the computer tool family. The model is
          served the family's tool with any members disabled via `configs`
          removed from its schema. Every member is enabled by default, zoom
          included. The single-tool options `display_number` and
          `enable_zoom` are not fields of a toolset entry — it carries only
          `type`, `configs`, and `cache_control`; zoom is controlled
          via `configs.zoom.enabled`.

          - `type: "computer_toolset_20260801"`

          - `cache_control: optional BetaCacheControlEphemeral or null`

            Create a cache control breakpoint at this content block.

          - `configs: optional BetaComputerToolsetConfigs or null`

            Sparse per-member overrides, keyed by member name. Absent, null, and {} are equivalent; a member's defaults apply wherever its key is absent.

            - `type: optional BetaComputerTypeConfig or null`

              `type`'s config overrides.

              - `defer_loading: optional boolean or null`

                Defer loading for this member. Must resolve to the same value on every enabled member of the toolset.

              - `enabled: optional boolean or null`

                Whether this member is offered to the model. Default is per member, per the toolset's documentation. A member whose enabled resolves false is withheld from the served schema.

            - `cursor_position: optional BetaComputerCursorPositionConfig or null`

              `cursor_position`'s config overrides.

              - `defer_loading: optional boolean or null`

                Defer loading for this member. Must resolve to the same value on every enabled member of the toolset.

              - `enabled: optional boolean or null`

                Whether this member is offered to the model. Default is per member, per the toolset's documentation. A member whose enabled resolves false is withheld from the served schema.

            - `double_click: optional BetaComputerDoubleClickConfig or null`

              `double_click`'s config overrides.

              - `defer_loading: optional boolean or null`

                Defer loading for this member. Must resolve to the same value on every enabled member of the toolset.

              - `enabled: optional boolean or null`

                Whether this member is offered to the model. Default is per member, per the toolset's documentation. A member whose enabled resolves false is withheld from the served schema.

            - `hold_key: optional BetaComputerHoldKeyConfig or null`

              `hold_key`'s config overrides.

              - `defer_loading: optional boolean or null`

                Defer loading for this member. Must resolve to the same value on every enabled member of the toolset.

              - `enabled: optional boolean or null`

                Whether this member is offered to the model. Default is per member, per the toolset's documentation. A member whose enabled resolves false is withheld from the served schema.

            - `key: optional BetaComputerKeyConfig or null`

              `key`'s config overrides.

              - `defer_loading: optional boolean or null`

                Defer loading for this member. Must resolve to the same value on every enabled member of the toolset.

              - `enabled: optional boolean or null`

                Whether this member is offered to the model. Default is per member, per the toolset's documentation. A member whose enabled resolves false is withheld from the served schema.

            - `left_click: optional BetaComputerLeftClickConfig or null`

              `left_click`'s config overrides.

              - `defer_loading: optional boolean or null`

                Defer loading for this member. Must resolve to the same value on every enabled member of the toolset.

              - `enabled: optional boolean or null`

                Whether this member is offered to the model. Default is per member, per the toolset's documentation. A member whose enabled resolves false is withheld from the served schema.

            - `left_click_drag: optional BetaComputerLeftClickDragConfig or null`

              `left_click_drag`'s config overrides.

              - `defer_loading: optional boolean or null`

                Defer loading for this member. Must resolve to the same value on every enabled member of the toolset.

              - `enabled: optional boolean or null`

                Whether this member is offered to the model. Default is per member, per the toolset's documentation. A member whose enabled resolves false is withheld from the served schema.

            - `left_mouse_down: optional BetaComputerLeftMouseDownConfig or null`

              `left_mouse_down`'s config overrides.

              - `defer_loading: optional boolean or null`

                Defer loading for this member. Must resolve to the same value on every enabled member of the toolset.

              - `enabled: optional boolean or null`

                Whether this member is offered to the model. Default is per member, per the toolset's documentation. A member whose enabled resolves false is withheld from the served schema.

            - `left_mouse_up: optional BetaComputerLeftMouseUpConfig or null`

              `left_mouse_up`'s config overrides.

              - `defer_loading: optional boolean or null`

                Defer loading for this member. Must resolve to the same value on every enabled member of the toolset.

              - `enabled: optional boolean or null`

                Whether this member is offered to the model. Default is per member, per the toolset's documentation. A member whose enabled resolves false is withheld from the served schema.

            - `middle_click: optional BetaComputerMiddleClickConfig or null`

              `middle_click`'s config overrides.

              - `defer_loading: optional boolean or null`

                Defer loading for this member. Must resolve to the same value on every enabled member of the toolset.

              - `enabled: optional boolean or null`

                Whether this member is offered to the model. Default is per member, per the toolset's documentation. A member whose enabled resolves false is withheld from the served schema.

            - `mouse_move: optional BetaComputerMouseMoveConfig or null`

              `mouse_move`'s config overrides.

              - `defer_loading: optional boolean or null`

                Defer loading for this member. Must resolve to the same value on every enabled member of the toolset.

              - `enabled: optional boolean or null`

                Whether this member is offered to the model. Default is per member, per the toolset's documentation. A member whose enabled resolves false is withheld from the served schema.

            - `right_click: optional BetaComputerRightClickConfig or null`

              `right_click`'s config overrides.

              - `defer_loading: optional boolean or null`

                Defer loading for this member. Must resolve to the same value on every enabled member of the toolset.

              - `enabled: optional boolean or null`

                Whether this member is offered to the model. Default is per member, per the toolset's documentation. A member whose enabled resolves false is withheld from the served schema.

            - `screenshot: optional BetaComputerScreenshotConfig or null`

              `screenshot`'s config overrides.

              - `defer_loading: optional boolean or null`

                Defer loading for this member. Must resolve to the same value on every enabled member of the toolset.

              - `enabled: optional boolean or null`

                Whether this member is offered to the model. Default is per member, per the toolset's documentation. A member whose enabled resolves false is withheld from the served schema.

            - `scroll: optional BetaComputerScrollConfig or null`

              `scroll`'s config overrides.

              - `defer_loading: optional boolean or null`

                Defer loading for this member. Must resolve to the same value on every enabled member of the toolset.

              - `enabled: optional boolean or null`

                Whether this member is offered to the model. Default is per member, per the toolset's documentation. A member whose enabled resolves false is withheld from the served schema.

            - `triple_click: optional BetaComputerTripleClickConfig or null`

              `triple_click`'s config overrides.

              - `defer_loading: optional boolean or null`

                Defer loading for this member. Must resolve to the same value on every enabled member of the toolset.

              - `enabled: optional boolean or null`

                Whether this member is offered to the model. Default is per member, per the toolset's documentation. A member whose enabled resolves false is withheld from the served schema.

            - `wait: optional BetaComputerWaitConfig or null`

              `wait`'s config overrides.

              - `defer_loading: optional boolean or null`

                Defer loading for this member. Must resolve to the same value on every enabled member of the toolset.

              - `enabled: optional boolean or null`

                Whether this member is offered to the model. Default is per member, per the toolset's documentation. A member whose enabled resolves false is withheld from the served schema.

            - `zoom: optional BetaComputerZoomConfig or null`

              `zoom`'s config overrides.

              - `defer_loading: optional boolean or null`

                Defer loading for this member. Must resolve to the same value on every enabled member of the toolset.

              - `enabled: optional boolean or null`

                Whether this member is offered to the model. Default is per member, per the toolset's documentation. A member whose enabled resolves false is withheld from the served schema.

        - `BetaToolTextEditor20250124 object`

          - `type: "text_editor_20250124"`

          - `name: "str_replace_editor"`

            Name of the tool.

            This is how the tool will be called by the model and in `tool_use` blocks.

          - `allowed_callers: optional array of "direct" or "code_execution_20250825" or "code_execution_20260120" or "code_execution_20260521"`

            - `"direct"`

            - `"code_execution_20250825"`

            - `"code_execution_20260120"`

            - `"code_execution_20260521"`

          - `cache_control: optional BetaCacheControlEphemeral or null`

            Create a cache control breakpoint at this content block.

          - `defer_loading: optional boolean`

            If true, tool will not be included in initial system prompt. Only loaded when returned via tool_reference from tool search.

          - `input_examples: optional array of map[unknown]`

          - `strict: optional boolean`

            When true, guarantees schema validation on tool names and inputs

        - `BetaToolTextEditor20250429 object`

          - `type: "text_editor_20250429"`

          - `name: "str_replace_based_edit_tool"`

            Name of the tool.

            This is how the tool will be called by the model and in `tool_use` blocks.

          - `allowed_callers: optional array of "direct" or "code_execution_20250825" or "code_execution_20260120" or "code_execution_20260521"`

            - `"direct"`

            - `"code_execution_20250825"`

            - `"code_execution_20260120"`

            - `"code_execution_20260521"`

          - `cache_control: optional BetaCacheControlEphemeral or null`

            Create a cache control breakpoint at this content block.

          - `defer_loading: optional boolean`

            If true, tool will not be included in initial system prompt. Only loaded when returned via tool_reference from tool search.

          - `input_examples: optional array of map[unknown]`

          - `strict: optional boolean`

            When true, guarantees schema validation on tool names and inputs

        - `BetaToolTextEditor20250728 object`

          - `type: "text_editor_20250728"`

          - `name: "str_replace_based_edit_tool"`

            Name of the tool.

            This is how the tool will be called by the model and in `tool_use` blocks.

          - `allowed_callers: optional array of "direct" or "code_execution_20250825" or "code_execution_20260120" or "code_execution_20260521"`

            - `"direct"`

            - `"code_execution_20250825"`

            - `"code_execution_20260120"`

            - `"code_execution_20260521"`

          - `cache_control: optional BetaCacheControlEphemeral or null`

            Create a cache control breakpoint at this content block.

          - `defer_loading: optional boolean`

            If true, tool will not be included in initial system prompt. Only loaded when returned via tool_reference from tool search.

          - `input_examples: optional array of map[unknown]`

          - `max_characters: optional number or null`

            Maximum number of characters to display when viewing a file. If not specified, defaults to displaying the full file.

            minimum: 1

          - `strict: optional boolean`

            When true, guarantees schema validation on tool names and inputs

        - `BetaWebSearchTool20250305 object`

          - `type: "web_search_20250305"`

          - `name: "web_search"`

            Name of the tool.

            This is how the tool will be called by the model and in `tool_use` blocks.

          - `allowed_callers: optional array of "direct" or "code_execution_20250825" or "code_execution_20260120" or "code_execution_20260521"`

            - `"direct"`

            - `"code_execution_20250825"`

            - `"code_execution_20260120"`

            - `"code_execution_20260521"`

          - `allowed_domains: optional array of string or null`

            If provided, only these domains will be included in results. Cannot be used alongside `blocked_domains`.

          - `blocked_domains: optional array of string or null`

            If provided, these domains will never appear in results. Cannot be used alongside `allowed_domains`.

          - `cache_control: optional BetaCacheControlEphemeral or null`

            Create a cache control breakpoint at this content block.

          - `defer_loading: optional boolean`

            If true, tool will not be included in initial system prompt. Only loaded when returned via tool_reference from tool search.

          - `max_uses: optional number or null`

            Maximum number of times the tool can be used in the API request.

            minimum: 1

          - `strict: optional boolean`

            When true, guarantees schema validation on tool names and inputs

          - `user_location: optional BetaUserLocation or null`

            Parameters for the user's location. Used to provide more relevant search results.

            - `type: "approximate"`

            - `city: optional string or null`

              The city of the user.

              minLength: 1, maxLength: 255

            - `country: optional string or null`

              The two letter [ISO country code](https://en.wikipedia.org/wiki/ISO_3166-1_alpha-2) of the user.

              minLength: 2, maxLength: 2

            - `region: optional string or null`

              The region of the user.

              minLength: 1, maxLength: 255

            - `timezone: optional string or null`

              The [IANA timezone](https://nodatime.org/TimeZones) of the user.

              minLength: 1, maxLength: 255

        - `BetaWebFetchTool20250910 object`

          - `type: "web_fetch_20250910"`

          - `name: "web_fetch"`

            Name of the tool.

            This is how the tool will be called by the model and in `tool_use` blocks.

          - `allowed_callers: optional array of "direct" or "code_execution_20250825" or "code_execution_20260120" or "code_execution_20260521"`

            - `"direct"`

            - `"code_execution_20250825"`

            - `"code_execution_20260120"`

            - `"code_execution_20260521"`

          - `allowed_domains: optional array of string or null`

            List of domains to allow fetching from

          - `blocked_domains: optional array of string or null`

            List of domains to block fetching from

          - `cache_control: optional BetaCacheControlEphemeral or null`

            Create a cache control breakpoint at this content block.

          - `citations: optional BetaCitationsConfigParam or null`

            Citations configuration for fetched documents. Citations are disabled by default.

            - `enabled: optional boolean`

          - `defer_loading: optional boolean`

            If true, tool will not be included in initial system prompt. Only loaded when returned via tool_reference from tool search.

          - `max_content_tokens: optional number or null`

            Maximum number of tokens used by including web page text content in the context. The limit is approximate and does not apply to binary content such as PDFs.

            minimum: 1

          - `max_uses: optional number or null`

            Maximum number of times the tool can be used in the API request.

            minimum: 1

          - `strict: optional boolean`

            When true, guarantees schema validation on tool names and inputs

          - `url_sources: optional BetaWebFetchURLSources or null`

            Which sources contribute to the set of URLs the tool may fetch. Omitted means every source.

            - `client_tool_results: optional BetaWebFetchURLSourceAll or BetaWebFetchURLSourceNone or BetaWebFetchURLSourceOnly or BetaWebFetchURLSourceExcept`

              Which client tools' results contribute fetchable URLs: "all", "none", or an only or except list of client tool names from tools[].

              - `BetaWebFetchURLSourceAll object`

                The `url_sources` variant under which a source contributes in
                full: every result of the tool filter's source, or all user input.

                - `type: "all"`

              - `BetaWebFetchURLSourceNone object`

                The `url_sources` variant under which a source contributes nothing:
                no result of the tool filter's source, or no user input.

                - `type: "none"`

              - `BetaWebFetchURLSourceOnly object`

                The tool filter variant under which only the named tools' results
                contribute.

                - `type: "only"`

                - `tools: array of BetaWebFetchURLSourceToolReference`

                  - `type: "tool_reference"`

                  - `name: string`

              - `BetaWebFetchURLSourceExcept object`

                The tool filter variant under which every result but the named
                tools' contributes.

                - `type: "except"`

                - `tools: array of BetaWebFetchURLSourceToolReference`

                  - `type: "tool_reference"`

                  - `name: string`

            - `server_tool_results: optional BetaWebFetchURLSourceAll or BetaWebFetchURLSourceNone or BetaWebFetchURLSourceOnly or BetaWebFetchURLSourceExcept`

              Which server tools' results contribute fetchable URLs: "all", "none", or an only or except list of server tool names from tools[]; only web_search and web_fetch results ever contribute.

              - `BetaWebFetchURLSourceAll object`

                The `url_sources` variant under which a source contributes in
                full: every result of the tool filter's source, or all user input.

              - `BetaWebFetchURLSourceNone object`

                The `url_sources` variant under which a source contributes nothing:
                no result of the tool filter's source, or no user input.

              - `BetaWebFetchURLSourceOnly object`

                The tool filter variant under which only the named tools' results
                contribute.

              - `BetaWebFetchURLSourceExcept object`

                The tool filter variant under which every result but the named
                tools' contributes.

            - `user_input: optional BetaWebFetchURLSourceAll or BetaWebFetchURLSourceNone`

              Whether URLs in user messages are fetchable: "all" or "none".

              - `BetaWebFetchURLSourceAll object`

                The `url_sources` variant under which a source contributes in
                full: every result of the tool filter's source, or all user input.

              - `BetaWebFetchURLSourceNone object`

                The `url_sources` variant under which a source contributes nothing:
                no result of the tool filter's source, or no user input.

        - `BetaWebSearchTool20260209 object`

          - `type: "web_search_20260209"`

          - `name: "web_search"`

            Name of the tool.

            This is how the tool will be called by the model and in `tool_use` blocks.

          - `allowed_callers: optional array of "direct" or "code_execution_20250825" or "code_execution_20260120" or "code_execution_20260521"`

            - `"direct"`

            - `"code_execution_20250825"`

            - `"code_execution_20260120"`

            - `"code_execution_20260521"`

          - `allowed_domains: optional array of string or null`

            If provided, only these domains will be included in results. Cannot be used alongside `blocked_domains`.

          - `blocked_domains: optional array of string or null`

            If provided, these domains will never appear in results. Cannot be used alongside `allowed_domains`.

          - `cache_control: optional BetaCacheControlEphemeral or null`

            Create a cache control breakpoint at this content block.

          - `defer_loading: optional boolean`

            If true, tool will not be included in initial system prompt. Only loaded when returned via tool_reference from tool search.

          - `max_uses: optional number or null`

            Maximum number of times the tool can be used in the API request.

            minimum: 1

          - `strict: optional boolean`

            When true, guarantees schema validation on tool names and inputs

          - `user_location: optional BetaUserLocation or null`

            Parameters for the user's location. Used to provide more relevant search results.

        - `BetaWebFetchTool20260209 object`

          - `type: "web_fetch_20260209"`

          - `name: "web_fetch"`

            Name of the tool.

            This is how the tool will be called by the model and in `tool_use` blocks.

          - `allowed_callers: optional array of "direct" or "code_execution_20250825" or "code_execution_20260120" or "code_execution_20260521"`

            - `"direct"`

            - `"code_execution_20250825"`

            - `"code_execution_20260120"`

            - `"code_execution_20260521"`

          - `allowed_domains: optional array of string or null`

            List of domains to allow fetching from

          - `blocked_domains: optional array of string or null`

            List of domains to block fetching from

          - `cache_control: optional BetaCacheControlEphemeral or null`

            Create a cache control breakpoint at this content block.

          - `citations: optional BetaCitationsConfigParam or null`

            Citations configuration for fetched documents. Citations are disabled by default.

          - `defer_loading: optional boolean`

            If true, tool will not be included in initial system prompt. Only loaded when returned via tool_reference from tool search.

          - `max_content_tokens: optional number or null`

            Maximum number of tokens used by including web page text content in the context. The limit is approximate and does not apply to binary content such as PDFs.

            minimum: 1

          - `max_uses: optional number or null`

            Maximum number of times the tool can be used in the API request.

            minimum: 1

          - `strict: optional boolean`

            When true, guarantees schema validation on tool names and inputs

          - `url_sources: optional BetaWebFetchURLSources or null`

            Which sources contribute to the set of URLs the tool may fetch. Omitted means every source.

        - `BetaWebFetchTool20260309 object`

          Web fetch tool with use_cache parameter for bypassing cached content.

          - `type: "web_fetch_20260309"`

          - `name: "web_fetch"`

            Name of the tool.

            This is how the tool will be called by the model and in `tool_use` blocks.

          - `allowed_callers: optional array of "direct" or "code_execution_20250825" or "code_execution_20260120" or "code_execution_20260521"`

            - `"direct"`

            - `"code_execution_20250825"`

            - `"code_execution_20260120"`

            - `"code_execution_20260521"`

          - `allowed_domains: optional array of string or null`

            List of domains to allow fetching from

          - `blocked_domains: optional array of string or null`

            List of domains to block fetching from

          - `cache_control: optional BetaCacheControlEphemeral or null`

            Create a cache control breakpoint at this content block.

          - `citations: optional BetaCitationsConfigParam or null`

            Citations configuration for fetched documents. Citations are disabled by default.

          - `defer_loading: optional boolean`

            If true, tool will not be included in initial system prompt. Only loaded when returned via tool_reference from tool search.

          - `max_content_tokens: optional number or null`

            Maximum number of tokens used by including web page text content in the context. The limit is approximate and does not apply to binary content such as PDFs.

            minimum: 1

          - `max_uses: optional number or null`

            Maximum number of times the tool can be used in the API request.

            minimum: 1

          - `strict: optional boolean`

            When true, guarantees schema validation on tool names and inputs

          - `url_sources: optional BetaWebFetchURLSources or null`

            Which sources contribute to the set of URLs the tool may fetch. Omitted means every source.

          - `use_cache: optional boolean`

            Whether to use cached content. Set to false to bypass the cache and fetch fresh content. Only set to false when the user explicitly requests fresh content or when fetching rapidly-changing sources.

        - `BetaWebSearchTool20260318 object`

          - `type: "web_search_20260318"`

          - `name: "web_search"`

            Name of the tool.

            This is how the tool will be called by the model and in `tool_use` blocks.

          - `allowed_callers: optional array of "direct" or "code_execution_20250825" or "code_execution_20260120" or "code_execution_20260521"`

            - `"direct"`

            - `"code_execution_20250825"`

            - `"code_execution_20260120"`

            - `"code_execution_20260521"`

          - `allowed_domains: optional array of string or null`

            If provided, only these domains will be included in results. Cannot be used alongside `blocked_domains`.

          - `blocked_domains: optional array of string or null`

            If provided, these domains will never appear in results. Cannot be used alongside `allowed_domains`.

          - `cache_control: optional BetaCacheControlEphemeral or null`

            Create a cache control breakpoint at this content block.

          - `defer_loading: optional boolean`

            If true, tool will not be included in initial system prompt. Only loaded when returned via tool_reference from tool search.

          - `max_uses: optional number or null`

            Maximum number of times the tool can be used in the API request.

            minimum: 1

          - `response_inclusion: optional "full" or "excluded"`

            How this tool's result blocks appear in the API response when the result was consumed by a completed code_execution call in the same turn. 'full' returns the complete content (default). 'excluded' drops the nested server_tool_use and result block pair entirely. Results from direct calls, or from code_execution calls that paused before completing, are always returned in full so they can be sent back on the next turn.

            - `"full"`

            - `"excluded"`

          - `strict: optional boolean`

            When true, guarantees schema validation on tool names and inputs

          - `user_location: optional BetaUserLocation or null`

            Parameters for the user's location. Used to provide more relevant search results.

        - `BetaWebFetchTool20260318 object`

          - `type: "web_fetch_20260318"`

          - `name: "web_fetch"`

            Name of the tool.

            This is how the tool will be called by the model and in `tool_use` blocks.

          - `allowed_callers: optional array of "direct" or "code_execution_20250825" or "code_execution_20260120" or "code_execution_20260521"`

            - `"direct"`

            - `"code_execution_20250825"`

            - `"code_execution_20260120"`

            - `"code_execution_20260521"`

          - `allowed_domains: optional array of string or null`

            List of domains to allow fetching from

          - `blocked_domains: optional array of string or null`

            List of domains to block fetching from

          - `cache_control: optional BetaCacheControlEphemeral or null`

            Create a cache control breakpoint at this content block.

          - `citations: optional BetaCitationsConfigParam or null`

            Citations configuration for fetched documents. Citations are disabled by default.

          - `defer_loading: optional boolean`

            If true, tool will not be included in initial system prompt. Only loaded when returned via tool_reference from tool search.

          - `max_content_tokens: optional number or null`

            Maximum number of tokens used by including web page text content in the context. The limit is approximate and does not apply to binary content such as PDFs.

            minimum: 1

          - `max_uses: optional number or null`

            Maximum number of times the tool can be used in the API request.

            minimum: 1

          - `response_inclusion: optional "full" or "excluded"`

            How this tool's result blocks appear in the API response when the result was consumed by a completed code_execution call in the same turn. 'full' returns the complete content (default). 'excluded' drops the nested server_tool_use and result block pair entirely. Results from direct calls, or from code_execution calls that paused before completing, are always returned in full so they can be sent back on the next turn.

            - `"full"`

            - `"excluded"`

          - `strict: optional boolean`

            When true, guarantees schema validation on tool names and inputs

          - `url_sources: optional BetaWebFetchURLSources or null`

            Which sources contribute to the set of URLs the tool may fetch. Omitted means every source.

          - `use_cache: optional boolean`

            Whether to use cached content. Set to false to bypass the cache and fetch fresh content. Only set to false when the user explicitly requests fresh content or when fetching rapidly-changing sources.

        - `BetaAdvisorTool20260301 object`

          - `type: "advisor_20260301"`

          - `model: Model`

            The model that will complete your prompt.

            See [models](https://docs.anthropic.com/en/docs/models-overview) for additional details and options.

            - `"claude-opus-5-6"`

              Powerful intelligence for coding, knowledge work, and long-running agents

            - `"claude-sonnet-5-6"`

              Efficient model for coding and agents

            - `"claude-fable-5-2"`

              Built for the most ambitious work in coding, enterprise workflows, and the sciences

            - `"claude-mythos-5-2"`

              Built for the most demanding cybersecurity and life sciences research, available through verification programs

            - `"claude-haiku-5-5"`

              Fastest model for high-volume, real-time tasks

            - `"claude-sonnet-5-5"`

              Efficient model for coding and agents

            - `"claude-fable-5-1"`

              Frontier intelligence for ambitious tasks across coding, scientific discovery, and enterprise workflows

            - `"claude-opus-5-5"`

              Powerful intelligence for coding, knowledge work, and long-running agents

            - `"claude-mythos-5-1"`

              Our most capable model for cybersecurity and biology research, available through trusted access programs

            - `"claude-sonnet-5"`

              Efficient model for coding and agents

            - `"claude-fable-5"`

              Next generation of intelligence for the hardest knowledge work and coding problems

            - `"claude-mythos-5"`

              Most capable model for cybersecurity and biology research

            - `"claude-opus-5"`

              Powerful intelligence for long-running agents and coding

            - `"claude-opus-4-8"`

              Powerful intelligence for long-running agents and coding

            - `"claude-opus-4-7"`

              Powerful intelligence for long-running agents and coding

            - `"claude-opus-4-6"`

              Powerful intelligence for long-running agents and coding

            - `"claude-sonnet-4-6"`

              Best combination of speed and intelligence

            - `"claude-haiku-4-5"`

            - `"claude-haiku-4-5-20251001"`

            - `"claude-opus-4-5"`

              **Deprecated**: Will reach end-of-life on January 22, 2027. Please migrate to claude-opus-5-5. Visit https://docs.anthropic.com/en/docs/resources/model-deprecations for more information.

              Powerful intelligence for long-running agents and coding

            - `"claude-opus-4-5-20251101"`

              **Deprecated**: Will reach end-of-life on January 22, 2027. Please migrate to claude-opus-5-5. Visit https://docs.anthropic.com/en/docs/resources/model-deprecations for more information.

              Powerful intelligence for long-running agents and coding

            - `string`

          - `name: "advisor"`

            Name of the tool.

            This is how the tool will be called by the model and in `tool_use` blocks.

          - `allowed_callers: optional array of "direct" or "code_execution_20250825" or "code_execution_20260120" or "code_execution_20260521"`

            - `"direct"`

            - `"code_execution_20250825"`

            - `"code_execution_20260120"`

            - `"code_execution_20260521"`

          - `cache_control: optional BetaCacheControlEphemeral or null`

            Create a cache control breakpoint at this content block.

          - `caching: optional BetaCacheControlEphemeral or null`

            Caching for the advisor's own prompt. When set, each advisor call writes a cache entry at the given TTL so subsequent calls in the same conversation read the stable prefix. When omitted, the advisor prompt is not cached.

          - `defer_loading: optional boolean`

            If true, tool will not be included in initial system prompt. Only loaded when returned via tool_reference from tool search.

          - `max_tokens: optional number or null`

            Bounds the advisor's total output (thinking + text) per call. When the advisor hits this cap, the returned advisor_result or advisor_redacted_result block carries stop_reason='max_tokens', and a truncation note is appended to the advice text the worker model sees (inside the encrypted blob in redacted mode). When set, the API also passes the advisor its remaining-token budget, so the advisor shapes its output toward the cap. When omitted, the advisor model's default output cap applies and the API doesn't pass a budget.

            minimum: 1024

          - `max_uses: optional number or null`

            Maximum number of times the tool can be used in the API request.

            minimum: 1

          - `strict: optional boolean`

            When true, guarantees schema validation on tool names and inputs

        - `BetaToolSearchToolBM25_20251119 object`

          - `type: "tool_search_tool_bm25_20251119" or "tool_search_tool_bm25"`

            - `"tool_search_tool_bm25_20251119"`

            - `"tool_search_tool_bm25"`

          - `name: "tool_search_tool_bm25"`

            Name of the tool.

            This is how the tool will be called by the model and in `tool_use` blocks.

          - `allowed_callers: optional array of "direct" or "code_execution_20250825" or "code_execution_20260120" or "code_execution_20260521"`

            - `"direct"`

            - `"code_execution_20250825"`

            - `"code_execution_20260120"`

            - `"code_execution_20260521"`

          - `cache_control: optional BetaCacheControlEphemeral or null`

            Create a cache control breakpoint at this content block.

          - `defer_loading: optional boolean`

            If true, tool will not be included in initial system prompt. Only loaded when returned via tool_reference from tool search.

          - `strict: optional boolean`

            When true, guarantees schema validation on tool names and inputs

        - `BetaToolSearchToolRegex20251119 object`

          - `type: "tool_search_tool_regex_20251119" or "tool_search_tool_regex"`

            - `"tool_search_tool_regex_20251119"`

            - `"tool_search_tool_regex"`

          - `name: "tool_search_tool_regex"`

            Name of the tool.

            This is how the tool will be called by the model and in `tool_use` blocks.

          - `allowed_callers: optional array of "direct" or "code_execution_20250825" or "code_execution_20260120" or "code_execution_20260521"`

            - `"direct"`

            - `"code_execution_20250825"`

            - `"code_execution_20260120"`

            - `"code_execution_20260521"`

          - `cache_control: optional BetaCacheControlEphemeral or null`

            Create a cache control breakpoint at this content block.

          - `defer_loading: optional boolean`

            If true, tool will not be included in initial system prompt. Only loaded when returned via tool_reference from tool search.

          - `strict: optional boolean`

            When true, guarantees schema validation on tool names and inputs

        - `BetaMCPToolset object`

          Configuration for a group of tools from an MCP server.

          Allows configuring enabled status and defer_loading for all tools
          from an MCP server, with optional per-tool overrides.

          - `type: "mcp_toolset"`

          - `mcp_server_name: string`

            Name of the MCP server to configure tools for

            minLength: 1, maxLength: 255

          - `cache_control: optional BetaCacheControlEphemeral or null`

            Create a cache control breakpoint at this content block.

          - `configs: optional map[BetaMCPToolConfig] or null`

            Configuration overrides for specific tools, keyed by tool name

            - `defer_loading: optional boolean`

            - `enabled: optional boolean`

          - `default_config: optional BetaMCPToolDefaultConfig`

            Default configuration applied to all tools from this server

            - `defer_loading: optional boolean`

            - `enabled: optional boolean`

          - `tools: optional array of BetaMCPToolParam or null`

            The server's tool listing, pinned: when present, the server is not asked for its tools before sampling and exactly these entries, with `default_config` and `configs` applied, are the toolset's tools. Copy it from the `mcp_tool_listing` block of an earlier response.

            - `input_schema: map[unknown]`

              The tool's input schema as the MCP server lists it, verbatim.

            - `name: string`

              The tool's name as the MCP server lists it (not prefixed with the server name).

              minLength: 1

            - `description: optional string or null`

              The tool's description as the MCP server lists it.

        - `BetaWaitTool20261101 object`

          The tool that the model calls when it has nothing to do until a running
          tool call has a result.

          Declare it from the first request of a conversation, so that `tools` does not
          change midway. A request must declare it once `messages` holds a `tool_result`
          whose `status` is `running`, or a later result for the same call.

          The API does not wait. After a `wait` call, send your next request when a
          result is ready, or when any `timeout_seconds` in the `wait` call's input or
          your `max_wait_seconds` has passed. In that request, answer the `wait` call
          with a `tool_result` of its own, and send each ready result as a `tool_result`
          with the `tool_use_id` of the call that it belongs to.

          - `type: "wait_20261101"`

          - `name: "wait"`

            Name of the tool.

            This is how the tool will be called by the model and in `tool_use` blocks.

          - `cache_control: optional BetaCacheControlEphemeral or null`

            Create a cache control breakpoint at this content block.

          - `max_wait_seconds: optional number`

            The longest that one wait may last, in seconds. The model is told this limit. The API does not enforce it, so your code must end the wait.

            minimum: 1, maximum: 86400

### Beta Response Tool Change MCP Tool Reference

- `BetaResponseToolChangeMCPToolReference object`

  Reference to a single MCP tool, by its server and its name on that
  server, as a `compaction` block's `tool_changes` entry reports it.
  Send it back unchanged with the block.

  - `type: "mcp_tool_reference"`

    default: mcp_tool_reference

  - `name: string`

  - `server_name: string`

### Beta Response Tool Change MCP Toolset Reference

- `BetaResponseToolChangeMCPToolsetReference object`

  Reference to every tool in the named MCP server's toolset, as a
  `compaction` block's `tool_changes` entry reports it. Send it back
  unchanged with the block.

  - `type: "mcp_toolset_reference"`

    default: mcp_toolset_reference

  - `server_name: string`

### Beta Response Tool Change Tool Reference

- `BetaResponseToolChangeToolReference object`

  Reference to a single tool, by the name the model uses to call it, as
  a `compaction` block's `tool_changes` entry reports it: a tool
  declared in `tools` or defined by an earlier `tool_addition` block.
  Send it back unchanged with the block.

  - `type: "tool_reference"`

    default: tool_reference

  - `name: string`

### Beta Response Tool Input Schema

- `BetaResponseToolInputSchema object`

  [JSON schema](https://json-schema.org/draft/2020-12) for this tool's input.

  This defines the shape of the `input` that your tool accepts and that the model will produce.

  - `type: "object"`

  - `properties: optional map[unknown] or null`

  - `required: optional array of string or null`

### Beta Response Tool Removal Block

- `BetaResponseToolRemovalBlock object`

  An entry of a `compaction` block's `tool_changes`: a tool of the
  request's `tools` (or an MCP tool or toolset) that the compacted range
  withdrew. Send it back unchanged.

  - `type: "tool_removal"`

    default: tool_removal

  - `tool: BetaResponseToolChangeToolReference or BetaResponseToolChangeMCPToolReference or BetaResponseToolChangeMCPToolsetReference`

    A reference to the withdrawn `tools` entry, MCP tool or MCP toolset.

    - `BetaResponseToolChangeToolReference object`

      Reference to a single tool, by the name the model uses to call it, as
      a `compaction` block's `tool_changes` entry reports it: a tool
      declared in `tools` or defined by an earlier `tool_addition` block.
      Send it back unchanged with the block.

      - `type: "tool_reference"`

        default: tool_reference

      - `name: string`

    - `BetaResponseToolChangeMCPToolReference object`

      Reference to a single MCP tool, by its server and its name on that
      server, as a `compaction` block's `tool_changes` entry reports it.
      Send it back unchanged with the block.

      - `type: "mcp_tool_reference"`

        default: mcp_tool_reference

      - `name: string`

      - `server_name: string`

    - `BetaResponseToolChangeMCPToolsetReference object`

      Reference to every tool in the named MCP server's toolset, as a
      `compaction` block's `tool_changes` entry reports it. Send it back
      unchanged with the block.

      - `type: "mcp_toolset_reference"`

        default: mcp_toolset_reference

      - `server_name: string`

### Beta Response Tool Union

- `BetaResponseToolUnion = BetaResponseTool or BetaToolBash20241022 or BetaToolBash20250124 or 26 more`

  - `BetaResponseTool object`

    A custom tool definition, as sent.

    - `type: optional "custom" or null`

    - `input_schema: BetaResponseToolInputSchema`

      [JSON schema](https://json-schema.org/draft/2020-12) for this tool's input.

      This defines the shape of the `input` that your tool accepts and that the model will produce.

      - `type: "object"`

      - `properties: optional map[unknown] or null`

      - `required: optional array of string or null`

    - `name: string`

      Name of the tool.

      This is how the tool will be called by the model and in `tool_use` blocks.

      minLength: 1, maxLength: 128, pattern: ^[a-zA-Z0-9_-]{1,128}$

    - `allowed_callers: optional array of "direct" or "code_execution_20250825" or "code_execution_20260120" or "code_execution_20260521"`

      - `"direct"`

      - `"code_execution_20250825"`

      - `"code_execution_20260120"`

      - `"code_execution_20260521"`

    - `defer_loading: optional boolean`

      If true, tool will not be included in initial system prompt. Only loaded when returned via tool_reference from tool search.

    - `description: optional string`

      Description of what this tool does.

      Tool descriptions should be as detailed as possible. The more information that the model has about what the tool is and how to use it, the better it will perform. You can use natural language descriptions to reinforce important aspects of the tool input JSON schema.

    - `eager_input_streaming: optional boolean or null`

      Enable eager input streaming for this tool. When true, tool input parameters will be streamed incrementally as they are generated, and types will be inferred on-the-fly rather than buffering the full JSON output. When false, streaming is disabled for this tool even if the fine-grained-tool-streaming beta is active. When null (default), uses the default behavior based on beta headers.

    - `input_examples: optional array of map[unknown]`

    - `strict: optional boolean`

      When true, guarantees schema validation on tool names and inputs

  - `BetaToolBash20241022 object`

    - `type: "bash_20241022"`

    - `name: "bash"`

      Name of the tool.

      This is how the tool will be called by the model and in `tool_use` blocks.

    - `allowed_callers: optional array of "direct" or "code_execution_20250825" or "code_execution_20260120" or "code_execution_20260521"`

      - `"direct"`

      - `"code_execution_20250825"`

      - `"code_execution_20260120"`

      - `"code_execution_20260521"`

    - `cache_control: optional BetaCacheControlEphemeral or null`

      Create a cache control breakpoint at this content block.

      - `type: "ephemeral"`

      - `ttl: optional "5m" or "1h"`

        The time-to-live for the cache control breakpoint.

        This may be one the following values:

        - `5m`: 5 minutes
        - `1h`: 1 hour

        Defaults to `5m`. See [prompt caching pricing](https://platform.claude.com/docs/en/build-with-claude/prompt-caching?sdk=http) for details.

        - `"5m"`

        - `"1h"`

    - `defer_loading: optional boolean`

      If true, tool will not be included in initial system prompt. Only loaded when returned via tool_reference from tool search.

    - `input_examples: optional array of map[unknown]`

    - `strict: optional boolean`

      When true, guarantees schema validation on tool names and inputs

  - `BetaToolBash20250124 object`

    - `type: "bash_20250124"`

    - `name: "bash"`

      Name of the tool.

      This is how the tool will be called by the model and in `tool_use` blocks.

    - `allowed_callers: optional array of "direct" or "code_execution_20250825" or "code_execution_20260120" or "code_execution_20260521"`

      - `"direct"`

      - `"code_execution_20250825"`

      - `"code_execution_20260120"`

      - `"code_execution_20260521"`

    - `cache_control: optional BetaCacheControlEphemeral or null`

      Create a cache control breakpoint at this content block.

    - `defer_loading: optional boolean`

      If true, tool will not be included in initial system prompt. Only loaded when returned via tool_reference from tool search.

    - `input_examples: optional array of map[unknown]`

    - `strict: optional boolean`

      When true, guarantees schema validation on tool names and inputs

  - `BetaCodeExecutionTool20250522 object`

    - `type: "code_execution_20250522"`

    - `name: "code_execution"`

      Name of the tool.

      This is how the tool will be called by the model and in `tool_use` blocks.

    - `allowed_callers: optional array of "direct" or "code_execution_20250825" or "code_execution_20260120" or "code_execution_20260521"`

      - `"direct"`

      - `"code_execution_20250825"`

      - `"code_execution_20260120"`

      - `"code_execution_20260521"`

    - `cache_control: optional BetaCacheControlEphemeral or null`

      Create a cache control breakpoint at this content block.

    - `defer_loading: optional boolean`

      If true, tool will not be included in initial system prompt. Only loaded when returned via tool_reference from tool search.

    - `strict: optional boolean`

      When true, guarantees schema validation on tool names and inputs

  - `BetaCodeExecutionTool20250825 object`

    - `type: "code_execution_20250825"`

    - `name: "code_execution"`

      Name of the tool.

      This is how the tool will be called by the model and in `tool_use` blocks.

    - `allowed_callers: optional array of "direct" or "code_execution_20250825" or "code_execution_20260120" or "code_execution_20260521"`

      - `"direct"`

      - `"code_execution_20250825"`

      - `"code_execution_20260120"`

      - `"code_execution_20260521"`

    - `cache_control: optional BetaCacheControlEphemeral or null`

      Create a cache control breakpoint at this content block.

    - `defer_loading: optional boolean`

      If true, tool will not be included in initial system prompt. Only loaded when returned via tool_reference from tool search.

    - `strict: optional boolean`

      When true, guarantees schema validation on tool names and inputs

  - `BetaCodeExecutionTool20260120 object`

    A `tools` entry for the code execution tool, version `code_execution_20260120`. It adds REPL state persistence to version `code_execution_20250825`.

    REPL state persistence applies with programmatic tool calling. With it, the Python interpreter state, such as variable bindings, persists across requests that reuse the container.

    See the [code execution tool guide](https://platform.claude.com/docs/en/agents-and-tools/tool-use/code-execution-tool?sdk=http#tool-versions) to learn what each tool version adds.

    - `type: "code_execution_20260120"`

    - `name: "code_execution"`

      Name of the tool.

      This is how the tool will be called by the model and in `tool_use` blocks.

    - `allowed_callers: optional array of "direct" or "code_execution_20250825" or "code_execution_20260120" or "code_execution_20260521"`

      - `"direct"`

      - `"code_execution_20250825"`

      - `"code_execution_20260120"`

      - `"code_execution_20260521"`

    - `cache_control: optional BetaCacheControlEphemeral or null`

      Create a cache control breakpoint at this content block.

    - `defer_loading: optional boolean`

      If true, tool will not be included in initial system prompt. Only loaded when returned via tool_reference from tool search.

    - `strict: optional boolean`

      When true, guarantees schema validation on tool names and inputs

  - `BetaCodeExecutionTool20260521 object`

    Code execution tool with REPL state persistence.

    - `type: "code_execution_20260521"`

    - `name: "code_execution"`

      Name of the tool.

      This is how the tool will be called by the model and in `tool_use` blocks.

    - `allowed_callers: optional array of "direct" or "code_execution_20250825" or "code_execution_20260120" or "code_execution_20260521"`

      - `"direct"`

      - `"code_execution_20250825"`

      - `"code_execution_20260120"`

      - `"code_execution_20260521"`

    - `cache_control: optional BetaCacheControlEphemeral or null`

      Create a cache control breakpoint at this content block.

    - `defer_loading: optional boolean`

      If true, tool will not be included in initial system prompt. Only loaded when returned via tool_reference from tool search.

    - `strict: optional boolean`

      When true, guarantees schema validation on tool names and inputs

  - `BetaBrowserToolset20260801 object`

    The browser toolset: a single `tools[]` entry (carrying no
    `name`) that declares the browser tool family. The model is served
    the family's tool with any members disabled via `configs` removed
    from its schema.

    - `type: "browser_toolset_20260801"`

    - `cache_control: optional BetaCacheControlEphemeral or null`

      Create a cache control breakpoint at this content block.

    - `configs: optional BetaBrowserToolsetConfigs or null`

      Sparse per-member overrides, keyed by member name. Absent, null, and {} are equivalent; a member's defaults apply wherever its key is absent.

      - `type: optional BetaBrowserTypeConfig or null`

        `type`'s config overrides.

        - `defer_loading: optional boolean or null`

          Defer loading for this member. Must resolve to the same value on every enabled member of the toolset.

        - `enabled: optional boolean or null`

          Whether this member is offered to the model. Default is per member, per the toolset's documentation. A member whose enabled resolves false is withheld from the served schema.

      - `close_tab: optional BetaBrowserCloseTabConfig or null`

        `close_tab`'s config overrides.

        - `defer_loading: optional boolean or null`

          Defer loading for this member. Must resolve to the same value on every enabled member of the toolset.

        - `enabled: optional boolean or null`

          Whether this member is offered to the model. Default is per member, per the toolset's documentation. A member whose enabled resolves false is withheld from the served schema.

      - `double_click: optional BetaBrowserDoubleClickConfig or null`

        `double_click`'s config overrides.

        - `defer_loading: optional boolean or null`

          Defer loading for this member. Must resolve to the same value on every enabled member of the toolset.

        - `enabled: optional boolean or null`

          Whether this member is offered to the model. Default is per member, per the toolset's documentation. A member whose enabled resolves false is withheld from the served schema.

      - `file_upload: optional BetaBrowserFileUploadConfig or null`

        `file_upload`'s config overrides.

        - `defer_loading: optional boolean or null`

          Defer loading for this member. Must resolve to the same value on every enabled member of the toolset.

        - `enabled: optional boolean or null`

          Whether this member is offered to the model. Default is per member, per the toolset's documentation. A member whose enabled resolves false is withheld from the served schema.

      - `find: optional BetaBrowserFindConfig or null`

        `find`'s config overrides.

        - `defer_loading: optional boolean or null`

          Defer loading for this member. Must resolve to the same value on every enabled member of the toolset.

        - `enabled: optional boolean or null`

          Whether this member is offered to the model. Default is per member, per the toolset's documentation. A member whose enabled resolves false is withheld from the served schema.

      - `form_input: optional BetaBrowserFormInputConfig or null`

        `form_input`'s config overrides.

        - `defer_loading: optional boolean or null`

          Defer loading for this member. Must resolve to the same value on every enabled member of the toolset.

        - `enabled: optional boolean or null`

          Whether this member is offered to the model. Default is per member, per the toolset's documentation. A member whose enabled resolves false is withheld from the served schema.

      - `get_page_text: optional BetaBrowserGetPageTextConfig or null`

        `get_page_text`'s config overrides.

        - `defer_loading: optional boolean or null`

          Defer loading for this member. Must resolve to the same value on every enabled member of the toolset.

        - `enabled: optional boolean or null`

          Whether this member is offered to the model. Default is per member, per the toolset's documentation. A member whose enabled resolves false is withheld from the served schema.

      - `hold_key: optional BetaBrowserHoldKeyConfig or null`

        `hold_key`'s config overrides.

        - `defer_loading: optional boolean or null`

          Defer loading for this member. Must resolve to the same value on every enabled member of the toolset.

        - `enabled: optional boolean or null`

          Whether this member is offered to the model. Default is per member, per the toolset's documentation. A member whose enabled resolves false is withheld from the served schema.

      - `hover: optional BetaBrowserHoverConfig or null`

        `hover`'s config overrides.

        - `defer_loading: optional boolean or null`

          Defer loading for this member. Must resolve to the same value on every enabled member of the toolset.

        - `enabled: optional boolean or null`

          Whether this member is offered to the model. Default is per member, per the toolset's documentation. A member whose enabled resolves false is withheld from the served schema.

      - `javascript_exec: optional BetaBrowserJavaScriptExecConfig or null`

        `javascript_exec`'s config overrides.

        - `defer_loading: optional boolean or null`

          Defer loading for this member. Must resolve to the same value on every enabled member of the toolset.

        - `enabled: optional boolean or null`

          Whether this member is offered to the model. Default is per member, per the toolset's documentation. A member whose enabled resolves false is withheld from the served schema.

      - `key: optional BetaBrowserKeyConfig or null`

        `key`'s config overrides.

        - `defer_loading: optional boolean or null`

          Defer loading for this member. Must resolve to the same value on every enabled member of the toolset.

        - `enabled: optional boolean or null`

          Whether this member is offered to the model. Default is per member, per the toolset's documentation. A member whose enabled resolves false is withheld from the served schema.

      - `left_click: optional BetaBrowserLeftClickConfig or null`

        `left_click`'s config overrides.

        - `defer_loading: optional boolean or null`

          Defer loading for this member. Must resolve to the same value on every enabled member of the toolset.

        - `enabled: optional boolean or null`

          Whether this member is offered to the model. Default is per member, per the toolset's documentation. A member whose enabled resolves false is withheld from the served schema.

      - `left_click_drag: optional BetaBrowserLeftClickDragConfig or null`

        `left_click_drag`'s config overrides.

        - `defer_loading: optional boolean or null`

          Defer loading for this member. Must resolve to the same value on every enabled member of the toolset.

        - `enabled: optional boolean or null`

          Whether this member is offered to the model. Default is per member, per the toolset's documentation. A member whose enabled resolves false is withheld from the served schema.

      - `left_mouse_down: optional BetaBrowserLeftMouseDownConfig or null`

        `left_mouse_down`'s config overrides.

        - `defer_loading: optional boolean or null`

          Defer loading for this member. Must resolve to the same value on every enabled member of the toolset.

        - `enabled: optional boolean or null`

          Whether this member is offered to the model. Default is per member, per the toolset's documentation. A member whose enabled resolves false is withheld from the served schema.

      - `left_mouse_up: optional BetaBrowserLeftMouseUpConfig or null`

        `left_mouse_up`'s config overrides.

        - `defer_loading: optional boolean or null`

          Defer loading for this member. Must resolve to the same value on every enabled member of the toolset.

        - `enabled: optional boolean or null`

          Whether this member is offered to the model. Default is per member, per the toolset's documentation. A member whose enabled resolves false is withheld from the served schema.

      - `list_tabs: optional BetaBrowserListTabsConfig or null`

        `list_tabs`'s config overrides.

        - `defer_loading: optional boolean or null`

          Defer loading for this member. Must resolve to the same value on every enabled member of the toolset.

        - `enabled: optional boolean or null`

          Whether this member is offered to the model. Default is per member, per the toolset's documentation. A member whose enabled resolves false is withheld from the served schema.

      - `middle_click: optional BetaBrowserMiddleClickConfig or null`

        `middle_click`'s config overrides.

        - `defer_loading: optional boolean or null`

          Defer loading for this member. Must resolve to the same value on every enabled member of the toolset.

        - `enabled: optional boolean or null`

          Whether this member is offered to the model. Default is per member, per the toolset's documentation. A member whose enabled resolves false is withheld from the served schema.

      - `mouse_move: optional BetaBrowserMouseMoveConfig or null`

        `mouse_move`'s config overrides.

        - `defer_loading: optional boolean or null`

          Defer loading for this member. Must resolve to the same value on every enabled member of the toolset.

        - `enabled: optional boolean or null`

          Whether this member is offered to the model. Default is per member, per the toolset's documentation. A member whose enabled resolves false is withheld from the served schema.

      - `navigate: optional BetaBrowserNavigateConfig or null`

        `navigate`'s config overrides.

        - `defer_loading: optional boolean or null`

          Defer loading for this member. Must resolve to the same value on every enabled member of the toolset.

        - `enabled: optional boolean or null`

          Whether this member is offered to the model. Default is per member, per the toolset's documentation. A member whose enabled resolves false is withheld from the served schema.

      - `new_tab: optional BetaBrowserNewTabConfig or null`

        `new_tab`'s config overrides.

        - `defer_loading: optional boolean or null`

          Defer loading for this member. Must resolve to the same value on every enabled member of the toolset.

        - `enabled: optional boolean or null`

          Whether this member is offered to the model. Default is per member, per the toolset's documentation. A member whose enabled resolves false is withheld from the served schema.

      - `read_console: optional BetaBrowserReadConsoleConfig or null`

        `read_console`'s config overrides.

        - `defer_loading: optional boolean or null`

          Defer loading for this member. Must resolve to the same value on every enabled member of the toolset.

        - `enabled: optional boolean or null`

          Whether this member is offered to the model. Default is per member, per the toolset's documentation. A member whose enabled resolves false is withheld from the served schema.

      - `read_network: optional BetaBrowserReadNetworkConfig or null`

        `read_network`'s config overrides.

        - `defer_loading: optional boolean or null`

          Defer loading for this member. Must resolve to the same value on every enabled member of the toolset.

        - `enabled: optional boolean or null`

          Whether this member is offered to the model. Default is per member, per the toolset's documentation. A member whose enabled resolves false is withheld from the served schema.

      - `read_page: optional BetaBrowserReadPageConfig or null`

        `read_page`'s config overrides.

        - `defer_loading: optional boolean or null`

          Defer loading for this member. Must resolve to the same value on every enabled member of the toolset.

        - `enabled: optional boolean or null`

          Whether this member is offered to the model. Default is per member, per the toolset's documentation. A member whose enabled resolves false is withheld from the served schema.

      - `right_click: optional BetaBrowserRightClickConfig or null`

        `right_click`'s config overrides.

        - `defer_loading: optional boolean or null`

          Defer loading for this member. Must resolve to the same value on every enabled member of the toolset.

        - `enabled: optional boolean or null`

          Whether this member is offered to the model. Default is per member, per the toolset's documentation. A member whose enabled resolves false is withheld from the served schema.

      - `screenshot: optional BetaBrowserScreenshotConfig or null`

        `screenshot`'s config overrides.

        - `defer_loading: optional boolean or null`

          Defer loading for this member. Must resolve to the same value on every enabled member of the toolset.

        - `enabled: optional boolean or null`

          Whether this member is offered to the model. Default is per member, per the toolset's documentation. A member whose enabled resolves false is withheld from the served schema.

      - `scroll: optional BetaBrowserScrollConfig or null`

        `scroll`'s config overrides.

        - `defer_loading: optional boolean or null`

          Defer loading for this member. Must resolve to the same value on every enabled member of the toolset.

        - `enabled: optional boolean or null`

          Whether this member is offered to the model. Default is per member, per the toolset's documentation. A member whose enabled resolves false is withheld from the served schema.

      - `scroll_to: optional BetaBrowserScrollToConfig or null`

        `scroll_to`'s config overrides.

        - `defer_loading: optional boolean or null`

          Defer loading for this member. Must resolve to the same value on every enabled member of the toolset.

        - `enabled: optional boolean or null`

          Whether this member is offered to the model. Default is per member, per the toolset's documentation. A member whose enabled resolves false is withheld from the served schema.

      - `switch_tab: optional BetaBrowserSwitchTabConfig or null`

        `switch_tab`'s config overrides.

        - `defer_loading: optional boolean or null`

          Defer loading for this member. Must resolve to the same value on every enabled member of the toolset.

        - `enabled: optional boolean or null`

          Whether this member is offered to the model. Default is per member, per the toolset's documentation. A member whose enabled resolves false is withheld from the served schema.

      - `triple_click: optional BetaBrowserTripleClickConfig or null`

        `triple_click`'s config overrides.

        - `defer_loading: optional boolean or null`

          Defer loading for this member. Must resolve to the same value on every enabled member of the toolset.

        - `enabled: optional boolean or null`

          Whether this member is offered to the model. Default is per member, per the toolset's documentation. A member whose enabled resolves false is withheld from the served schema.

      - `wait: optional BetaBrowserWaitConfig or null`

        `wait`'s config overrides.

        - `defer_loading: optional boolean or null`

          Defer loading for this member. Must resolve to the same value on every enabled member of the toolset.

        - `enabled: optional boolean or null`

          Whether this member is offered to the model. Default is per member, per the toolset's documentation. A member whose enabled resolves false is withheld from the served schema.

      - `zoom: optional BetaBrowserZoomConfig or null`

        `zoom`'s config overrides.

        - `defer_loading: optional boolean or null`

          Defer loading for this member. Must resolve to the same value on every enabled member of the toolset.

        - `enabled: optional boolean or null`

          Whether this member is offered to the model. Default is per member, per the toolset's documentation. A member whose enabled resolves false is withheld from the served schema.

  - `BetaToolComputerUse20241022 object`

    - `type: "computer_20241022"`

    - `display_height_px: number`

      The height of the display in pixels.

      minimum: 1

    - `display_width_px: number`

      The width of the display in pixels.

      minimum: 1

    - `name: "computer"`

      Name of the tool.

      This is how the tool will be called by the model and in `tool_use` blocks.

    - `allowed_callers: optional array of "direct" or "code_execution_20250825" or "code_execution_20260120" or "code_execution_20260521"`

      - `"direct"`

      - `"code_execution_20250825"`

      - `"code_execution_20260120"`

      - `"code_execution_20260521"`

    - `cache_control: optional BetaCacheControlEphemeral or null`

      Create a cache control breakpoint at this content block.

    - `defer_loading: optional boolean`

      If true, tool will not be included in initial system prompt. Only loaded when returned via tool_reference from tool search.

    - `display_number: optional number or null`

      The X11 display number (e.g. 0, 1) for the display.

      minimum: 0

    - `input_examples: optional array of map[unknown]`

    - `strict: optional boolean`

      When true, guarantees schema validation on tool names and inputs

  - `BetaMemoryTool20250818 object`

    - `type: "memory_20250818"`

    - `name: "memory"`

      Name of the tool.

      This is how the tool will be called by the model and in `tool_use` blocks.

    - `allowed_callers: optional array of "direct" or "code_execution_20250825" or "code_execution_20260120" or "code_execution_20260521"`

      - `"direct"`

      - `"code_execution_20250825"`

      - `"code_execution_20260120"`

      - `"code_execution_20260521"`

    - `cache_control: optional BetaCacheControlEphemeral or null`

      Create a cache control breakpoint at this content block.

    - `defer_loading: optional boolean`

      If true, tool will not be included in initial system prompt. Only loaded when returned via tool_reference from tool search.

    - `input_examples: optional array of map[unknown]`

    - `strict: optional boolean`

      When true, guarantees schema validation on tool names and inputs

  - `BetaToolComputerUse20250124 object`

    - `type: "computer_20250124"`

    - `display_height_px: number`

      The height of the display in pixels.

      minimum: 1

    - `display_width_px: number`

      The width of the display in pixels.

      minimum: 1

    - `name: "computer"`

      Name of the tool.

      This is how the tool will be called by the model and in `tool_use` blocks.

    - `allowed_callers: optional array of "direct" or "code_execution_20250825" or "code_execution_20260120" or "code_execution_20260521"`

      - `"direct"`

      - `"code_execution_20250825"`

      - `"code_execution_20260120"`

      - `"code_execution_20260521"`

    - `cache_control: optional BetaCacheControlEphemeral or null`

      Create a cache control breakpoint at this content block.

    - `defer_loading: optional boolean`

      If true, tool will not be included in initial system prompt. Only loaded when returned via tool_reference from tool search.

    - `display_number: optional number or null`

      The X11 display number (e.g. 0, 1) for the display.

      minimum: 0

    - `input_examples: optional array of map[unknown]`

    - `strict: optional boolean`

      When true, guarantees schema validation on tool names and inputs

  - `BetaToolTextEditor20241022 object`

    - `type: "text_editor_20241022"`

    - `name: "str_replace_editor"`

      Name of the tool.

      This is how the tool will be called by the model and in `tool_use` blocks.

    - `allowed_callers: optional array of "direct" or "code_execution_20250825" or "code_execution_20260120" or "code_execution_20260521"`

      - `"direct"`

      - `"code_execution_20250825"`

      - `"code_execution_20260120"`

      - `"code_execution_20260521"`

    - `cache_control: optional BetaCacheControlEphemeral or null`

      Create a cache control breakpoint at this content block.

    - `defer_loading: optional boolean`

      If true, tool will not be included in initial system prompt. Only loaded when returned via tool_reference from tool search.

    - `input_examples: optional array of map[unknown]`

    - `strict: optional boolean`

      When true, guarantees schema validation on tool names and inputs

  - `BetaToolComputerUse20251124 object`

    - `type: "computer_20251124"`

    - `display_height_px: number`

      The height of the display in pixels.

      minimum: 1

    - `display_width_px: number`

      The width of the display in pixels.

      minimum: 1

    - `name: "computer"`

      Name of the tool.

      This is how the tool will be called by the model and in `tool_use` blocks.

    - `allowed_callers: optional array of "direct" or "code_execution_20250825" or "code_execution_20260120" or "code_execution_20260521"`

      - `"direct"`

      - `"code_execution_20250825"`

      - `"code_execution_20260120"`

      - `"code_execution_20260521"`

    - `cache_control: optional BetaCacheControlEphemeral or null`

      Create a cache control breakpoint at this content block.

    - `defer_loading: optional boolean`

      If true, tool will not be included in initial system prompt. Only loaded when returned via tool_reference from tool search.

    - `display_number: optional number or null`

      The X11 display number (e.g. 0, 1) for the display.

      minimum: 0

    - `enable_zoom: optional boolean`

      Whether to enable an action to take a zoomed-in screenshot of the screen.

    - `input_examples: optional array of map[unknown]`

    - `strict: optional boolean`

      When true, guarantees schema validation on tool names and inputs

  - `BetaComputerToolset20260801 object`

    The computer toolset: a single `tools[]` entry (carrying no
    `name`) that declares the computer tool family. The model is
    served the family's tool with any members disabled via `configs`
    removed from its schema. Every member is enabled by default, zoom
    included. The single-tool options `display_number` and
    `enable_zoom` are not fields of a toolset entry — it carries only
    `type`, `configs`, and `cache_control`; zoom is controlled
    via `configs.zoom.enabled`.

    - `type: "computer_toolset_20260801"`

    - `cache_control: optional BetaCacheControlEphemeral or null`

      Create a cache control breakpoint at this content block.

    - `configs: optional BetaComputerToolsetConfigs or null`

      Sparse per-member overrides, keyed by member name. Absent, null, and {} are equivalent; a member's defaults apply wherever its key is absent.

      - `type: optional BetaComputerTypeConfig or null`

        `type`'s config overrides.

        - `defer_loading: optional boolean or null`

          Defer loading for this member. Must resolve to the same value on every enabled member of the toolset.

        - `enabled: optional boolean or null`

          Whether this member is offered to the model. Default is per member, per the toolset's documentation. A member whose enabled resolves false is withheld from the served schema.

      - `cursor_position: optional BetaComputerCursorPositionConfig or null`

        `cursor_position`'s config overrides.

        - `defer_loading: optional boolean or null`

          Defer loading for this member. Must resolve to the same value on every enabled member of the toolset.

        - `enabled: optional boolean or null`

          Whether this member is offered to the model. Default is per member, per the toolset's documentation. A member whose enabled resolves false is withheld from the served schema.

      - `double_click: optional BetaComputerDoubleClickConfig or null`

        `double_click`'s config overrides.

        - `defer_loading: optional boolean or null`

          Defer loading for this member. Must resolve to the same value on every enabled member of the toolset.

        - `enabled: optional boolean or null`

          Whether this member is offered to the model. Default is per member, per the toolset's documentation. A member whose enabled resolves false is withheld from the served schema.

      - `hold_key: optional BetaComputerHoldKeyConfig or null`

        `hold_key`'s config overrides.

        - `defer_loading: optional boolean or null`

          Defer loading for this member. Must resolve to the same value on every enabled member of the toolset.

        - `enabled: optional boolean or null`

          Whether this member is offered to the model. Default is per member, per the toolset's documentation. A member whose enabled resolves false is withheld from the served schema.

      - `key: optional BetaComputerKeyConfig or null`

        `key`'s config overrides.

        - `defer_loading: optional boolean or null`

          Defer loading for this member. Must resolve to the same value on every enabled member of the toolset.

        - `enabled: optional boolean or null`

          Whether this member is offered to the model. Default is per member, per the toolset's documentation. A member whose enabled resolves false is withheld from the served schema.

      - `left_click: optional BetaComputerLeftClickConfig or null`

        `left_click`'s config overrides.

        - `defer_loading: optional boolean or null`

          Defer loading for this member. Must resolve to the same value on every enabled member of the toolset.

        - `enabled: optional boolean or null`

          Whether this member is offered to the model. Default is per member, per the toolset's documentation. A member whose enabled resolves false is withheld from the served schema.

      - `left_click_drag: optional BetaComputerLeftClickDragConfig or null`

        `left_click_drag`'s config overrides.

        - `defer_loading: optional boolean or null`

          Defer loading for this member. Must resolve to the same value on every enabled member of the toolset.

        - `enabled: optional boolean or null`

          Whether this member is offered to the model. Default is per member, per the toolset's documentation. A member whose enabled resolves false is withheld from the served schema.

      - `left_mouse_down: optional BetaComputerLeftMouseDownConfig or null`

        `left_mouse_down`'s config overrides.

        - `defer_loading: optional boolean or null`

          Defer loading for this member. Must resolve to the same value on every enabled member of the toolset.

        - `enabled: optional boolean or null`

          Whether this member is offered to the model. Default is per member, per the toolset's documentation. A member whose enabled resolves false is withheld from the served schema.

      - `left_mouse_up: optional BetaComputerLeftMouseUpConfig or null`

        `left_mouse_up`'s config overrides.

        - `defer_loading: optional boolean or null`

          Defer loading for this member. Must resolve to the same value on every enabled member of the toolset.

        - `enabled: optional boolean or null`

          Whether this member is offered to the model. Default is per member, per the toolset's documentation. A member whose enabled resolves false is withheld from the served schema.

      - `middle_click: optional BetaComputerMiddleClickConfig or null`

        `middle_click`'s config overrides.

        - `defer_loading: optional boolean or null`

          Defer loading for this member. Must resolve to the same value on every enabled member of the toolset.

        - `enabled: optional boolean or null`

          Whether this member is offered to the model. Default is per member, per the toolset's documentation. A member whose enabled resolves false is withheld from the served schema.

      - `mouse_move: optional BetaComputerMouseMoveConfig or null`

        `mouse_move`'s config overrides.

        - `defer_loading: optional boolean or null`

          Defer loading for this member. Must resolve to the same value on every enabled member of the toolset.

        - `enabled: optional boolean or null`

          Whether this member is offered to the model. Default is per member, per the toolset's documentation. A member whose enabled resolves false is withheld from the served schema.

      - `right_click: optional BetaComputerRightClickConfig or null`

        `right_click`'s config overrides.

        - `defer_loading: optional boolean or null`

          Defer loading for this member. Must resolve to the same value on every enabled member of the toolset.

        - `enabled: optional boolean or null`

          Whether this member is offered to the model. Default is per member, per the toolset's documentation. A member whose enabled resolves false is withheld from the served schema.

      - `screenshot: optional BetaComputerScreenshotConfig or null`

        `screenshot`'s config overrides.

        - `defer_loading: optional boolean or null`

          Defer loading for this member. Must resolve to the same value on every enabled member of the toolset.

        - `enabled: optional boolean or null`

          Whether this member is offered to the model. Default is per member, per the toolset's documentation. A member whose enabled resolves false is withheld from the served schema.

      - `scroll: optional BetaComputerScrollConfig or null`

        `scroll`'s config overrides.

        - `defer_loading: optional boolean or null`

          Defer loading for this member. Must resolve to the same value on every enabled member of the toolset.

        - `enabled: optional boolean or null`

          Whether this member is offered to the model. Default is per member, per the toolset's documentation. A member whose enabled resolves false is withheld from the served schema.

      - `triple_click: optional BetaComputerTripleClickConfig or null`

        `triple_click`'s config overrides.

        - `defer_loading: optional boolean or null`

          Defer loading for this member. Must resolve to the same value on every enabled member of the toolset.

        - `enabled: optional boolean or null`

          Whether this member is offered to the model. Default is per member, per the toolset's documentation. A member whose enabled resolves false is withheld from the served schema.

      - `wait: optional BetaComputerWaitConfig or null`

        `wait`'s config overrides.

        - `defer_loading: optional boolean or null`

          Defer loading for this member. Must resolve to the same value on every enabled member of the toolset.

        - `enabled: optional boolean or null`

          Whether this member is offered to the model. Default is per member, per the toolset's documentation. A member whose enabled resolves false is withheld from the served schema.

      - `zoom: optional BetaComputerZoomConfig or null`

        `zoom`'s config overrides.

        - `defer_loading: optional boolean or null`

          Defer loading for this member. Must resolve to the same value on every enabled member of the toolset.

        - `enabled: optional boolean or null`

          Whether this member is offered to the model. Default is per member, per the toolset's documentation. A member whose enabled resolves false is withheld from the served schema.

  - `BetaToolTextEditor20250124 object`

    - `type: "text_editor_20250124"`

    - `name: "str_replace_editor"`

      Name of the tool.

      This is how the tool will be called by the model and in `tool_use` blocks.

    - `allowed_callers: optional array of "direct" or "code_execution_20250825" or "code_execution_20260120" or "code_execution_20260521"`

      - `"direct"`

      - `"code_execution_20250825"`

      - `"code_execution_20260120"`

      - `"code_execution_20260521"`

    - `cache_control: optional BetaCacheControlEphemeral or null`

      Create a cache control breakpoint at this content block.

    - `defer_loading: optional boolean`

      If true, tool will not be included in initial system prompt. Only loaded when returned via tool_reference from tool search.

    - `input_examples: optional array of map[unknown]`

    - `strict: optional boolean`

      When true, guarantees schema validation on tool names and inputs

  - `BetaToolTextEditor20250429 object`

    - `type: "text_editor_20250429"`

    - `name: "str_replace_based_edit_tool"`

      Name of the tool.

      This is how the tool will be called by the model and in `tool_use` blocks.

    - `allowed_callers: optional array of "direct" or "code_execution_20250825" or "code_execution_20260120" or "code_execution_20260521"`

      - `"direct"`

      - `"code_execution_20250825"`

      - `"code_execution_20260120"`

      - `"code_execution_20260521"`

    - `cache_control: optional BetaCacheControlEphemeral or null`

      Create a cache control breakpoint at this content block.

    - `defer_loading: optional boolean`

      If true, tool will not be included in initial system prompt. Only loaded when returned via tool_reference from tool search.

    - `input_examples: optional array of map[unknown]`

    - `strict: optional boolean`

      When true, guarantees schema validation on tool names and inputs

  - `BetaToolTextEditor20250728 object`

    - `type: "text_editor_20250728"`

    - `name: "str_replace_based_edit_tool"`

      Name of the tool.

      This is how the tool will be called by the model and in `tool_use` blocks.

    - `allowed_callers: optional array of "direct" or "code_execution_20250825" or "code_execution_20260120" or "code_execution_20260521"`

      - `"direct"`

      - `"code_execution_20250825"`

      - `"code_execution_20260120"`

      - `"code_execution_20260521"`

    - `cache_control: optional BetaCacheControlEphemeral or null`

      Create a cache control breakpoint at this content block.

    - `defer_loading: optional boolean`

      If true, tool will not be included in initial system prompt. Only loaded when returned via tool_reference from tool search.

    - `input_examples: optional array of map[unknown]`

    - `max_characters: optional number or null`

      Maximum number of characters to display when viewing a file. If not specified, defaults to displaying the full file.

      minimum: 1

    - `strict: optional boolean`

      When true, guarantees schema validation on tool names and inputs

  - `BetaWebSearchTool20250305 object`

    - `type: "web_search_20250305"`

    - `name: "web_search"`

      Name of the tool.

      This is how the tool will be called by the model and in `tool_use` blocks.

    - `allowed_callers: optional array of "direct" or "code_execution_20250825" or "code_execution_20260120" or "code_execution_20260521"`

      - `"direct"`

      - `"code_execution_20250825"`

      - `"code_execution_20260120"`

      - `"code_execution_20260521"`

    - `allowed_domains: optional array of string or null`

      If provided, only these domains will be included in results. Cannot be used alongside `blocked_domains`.

    - `blocked_domains: optional array of string or null`

      If provided, these domains will never appear in results. Cannot be used alongside `allowed_domains`.

    - `cache_control: optional BetaCacheControlEphemeral or null`

      Create a cache control breakpoint at this content block.

    - `defer_loading: optional boolean`

      If true, tool will not be included in initial system prompt. Only loaded when returned via tool_reference from tool search.

    - `max_uses: optional number or null`

      Maximum number of times the tool can be used in the API request.

      minimum: 1

    - `strict: optional boolean`

      When true, guarantees schema validation on tool names and inputs

    - `user_location: optional BetaUserLocation or null`

      Parameters for the user's location. Used to provide more relevant search results.

      - `type: "approximate"`

      - `city: optional string or null`

        The city of the user.

        minLength: 1, maxLength: 255

      - `country: optional string or null`

        The two letter [ISO country code](https://en.wikipedia.org/wiki/ISO_3166-1_alpha-2) of the user.

        minLength: 2, maxLength: 2

      - `region: optional string or null`

        The region of the user.

        minLength: 1, maxLength: 255

      - `timezone: optional string or null`

        The [IANA timezone](https://nodatime.org/TimeZones) of the user.

        minLength: 1, maxLength: 255

  - `BetaWebFetchTool20250910 object`

    - `type: "web_fetch_20250910"`

    - `name: "web_fetch"`

      Name of the tool.

      This is how the tool will be called by the model and in `tool_use` blocks.

    - `allowed_callers: optional array of "direct" or "code_execution_20250825" or "code_execution_20260120" or "code_execution_20260521"`

      - `"direct"`

      - `"code_execution_20250825"`

      - `"code_execution_20260120"`

      - `"code_execution_20260521"`

    - `allowed_domains: optional array of string or null`

      List of domains to allow fetching from

    - `blocked_domains: optional array of string or null`

      List of domains to block fetching from

    - `cache_control: optional BetaCacheControlEphemeral or null`

      Create a cache control breakpoint at this content block.

    - `citations: optional BetaCitationsConfigParam or null`

      Citations configuration for fetched documents. Citations are disabled by default.

      - `enabled: optional boolean`

    - `defer_loading: optional boolean`

      If true, tool will not be included in initial system prompt. Only loaded when returned via tool_reference from tool search.

    - `max_content_tokens: optional number or null`

      Maximum number of tokens used by including web page text content in the context. The limit is approximate and does not apply to binary content such as PDFs.

      minimum: 1

    - `max_uses: optional number or null`

      Maximum number of times the tool can be used in the API request.

      minimum: 1

    - `strict: optional boolean`

      When true, guarantees schema validation on tool names and inputs

    - `url_sources: optional BetaWebFetchURLSources or null`

      Which sources contribute to the set of URLs the tool may fetch. Omitted means every source.

      - `client_tool_results: optional BetaWebFetchURLSourceAll or BetaWebFetchURLSourceNone or BetaWebFetchURLSourceOnly or BetaWebFetchURLSourceExcept`

        Which client tools' results contribute fetchable URLs: "all", "none", or an only or except list of client tool names from tools[].

        - `BetaWebFetchURLSourceAll object`

          The `url_sources` variant under which a source contributes in
          full: every result of the tool filter's source, or all user input.

          - `type: "all"`

        - `BetaWebFetchURLSourceNone object`

          The `url_sources` variant under which a source contributes nothing:
          no result of the tool filter's source, or no user input.

          - `type: "none"`

        - `BetaWebFetchURLSourceOnly object`

          The tool filter variant under which only the named tools' results
          contribute.

          - `type: "only"`

          - `tools: array of BetaWebFetchURLSourceToolReference`

            - `type: "tool_reference"`

            - `name: string`

        - `BetaWebFetchURLSourceExcept object`

          The tool filter variant under which every result but the named
          tools' contributes.

          - `type: "except"`

          - `tools: array of BetaWebFetchURLSourceToolReference`

            - `type: "tool_reference"`

            - `name: string`

      - `server_tool_results: optional BetaWebFetchURLSourceAll or BetaWebFetchURLSourceNone or BetaWebFetchURLSourceOnly or BetaWebFetchURLSourceExcept`

        Which server tools' results contribute fetchable URLs: "all", "none", or an only or except list of server tool names from tools[]; only web_search and web_fetch results ever contribute.

        - `BetaWebFetchURLSourceAll object`

          The `url_sources` variant under which a source contributes in
          full: every result of the tool filter's source, or all user input.

        - `BetaWebFetchURLSourceNone object`

          The `url_sources` variant under which a source contributes nothing:
          no result of the tool filter's source, or no user input.

        - `BetaWebFetchURLSourceOnly object`

          The tool filter variant under which only the named tools' results
          contribute.

        - `BetaWebFetchURLSourceExcept object`

          The tool filter variant under which every result but the named
          tools' contributes.

      - `user_input: optional BetaWebFetchURLSourceAll or BetaWebFetchURLSourceNone`

        Whether URLs in user messages are fetchable: "all" or "none".

        - `BetaWebFetchURLSourceAll object`

          The `url_sources` variant under which a source contributes in
          full: every result of the tool filter's source, or all user input.

        - `BetaWebFetchURLSourceNone object`

          The `url_sources` variant under which a source contributes nothing:
          no result of the tool filter's source, or no user input.

  - `BetaWebSearchTool20260209 object`

    - `type: "web_search_20260209"`

    - `name: "web_search"`

      Name of the tool.

      This is how the tool will be called by the model and in `tool_use` blocks.

    - `allowed_callers: optional array of "direct" or "code_execution_20250825" or "code_execution_20260120" or "code_execution_20260521"`

      - `"direct"`

      - `"code_execution_20250825"`

      - `"code_execution_20260120"`

      - `"code_execution_20260521"`

    - `allowed_domains: optional array of string or null`

      If provided, only these domains will be included in results. Cannot be used alongside `blocked_domains`.

    - `blocked_domains: optional array of string or null`

      If provided, these domains will never appear in results. Cannot be used alongside `allowed_domains`.

    - `cache_control: optional BetaCacheControlEphemeral or null`

      Create a cache control breakpoint at this content block.

    - `defer_loading: optional boolean`

      If true, tool will not be included in initial system prompt. Only loaded when returned via tool_reference from tool search.

    - `max_uses: optional number or null`

      Maximum number of times the tool can be used in the API request.

      minimum: 1

    - `strict: optional boolean`

      When true, guarantees schema validation on tool names and inputs

    - `user_location: optional BetaUserLocation or null`

      Parameters for the user's location. Used to provide more relevant search results.

  - `BetaWebFetchTool20260209 object`

    - `type: "web_fetch_20260209"`

    - `name: "web_fetch"`

      Name of the tool.

      This is how the tool will be called by the model and in `tool_use` blocks.

    - `allowed_callers: optional array of "direct" or "code_execution_20250825" or "code_execution_20260120" or "code_execution_20260521"`

      - `"direct"`

      - `"code_execution_20250825"`

      - `"code_execution_20260120"`

      - `"code_execution_20260521"`

    - `allowed_domains: optional array of string or null`

      List of domains to allow fetching from

    - `blocked_domains: optional array of string or null`

      List of domains to block fetching from

    - `cache_control: optional BetaCacheControlEphemeral or null`

      Create a cache control breakpoint at this content block.

    - `citations: optional BetaCitationsConfigParam or null`

      Citations configuration for fetched documents. Citations are disabled by default.

    - `defer_loading: optional boolean`

      If true, tool will not be included in initial system prompt. Only loaded when returned via tool_reference from tool search.

    - `max_content_tokens: optional number or null`

      Maximum number of tokens used by including web page text content in the context. The limit is approximate and does not apply to binary content such as PDFs.

      minimum: 1

    - `max_uses: optional number or null`

      Maximum number of times the tool can be used in the API request.

      minimum: 1

    - `strict: optional boolean`

      When true, guarantees schema validation on tool names and inputs

    - `url_sources: optional BetaWebFetchURLSources or null`

      Which sources contribute to the set of URLs the tool may fetch. Omitted means every source.

  - `BetaWebFetchTool20260309 object`

    Web fetch tool with use_cache parameter for bypassing cached content.

    - `type: "web_fetch_20260309"`

    - `name: "web_fetch"`

      Name of the tool.

      This is how the tool will be called by the model and in `tool_use` blocks.

    - `allowed_callers: optional array of "direct" or "code_execution_20250825" or "code_execution_20260120" or "code_execution_20260521"`

      - `"direct"`

      - `"code_execution_20250825"`

      - `"code_execution_20260120"`

      - `"code_execution_20260521"`

    - `allowed_domains: optional array of string or null`

      List of domains to allow fetching from

    - `blocked_domains: optional array of string or null`

      List of domains to block fetching from

    - `cache_control: optional BetaCacheControlEphemeral or null`

      Create a cache control breakpoint at this content block.

    - `citations: optional BetaCitationsConfigParam or null`

      Citations configuration for fetched documents. Citations are disabled by default.

    - `defer_loading: optional boolean`

      If true, tool will not be included in initial system prompt. Only loaded when returned via tool_reference from tool search.

    - `max_content_tokens: optional number or null`

      Maximum number of tokens used by including web page text content in the context. The limit is approximate and does not apply to binary content such as PDFs.

      minimum: 1

    - `max_uses: optional number or null`

      Maximum number of times the tool can be used in the API request.

      minimum: 1

    - `strict: optional boolean`

      When true, guarantees schema validation on tool names and inputs

    - `url_sources: optional BetaWebFetchURLSources or null`

      Which sources contribute to the set of URLs the tool may fetch. Omitted means every source.

    - `use_cache: optional boolean`

      Whether to use cached content. Set to false to bypass the cache and fetch fresh content. Only set to false when the user explicitly requests fresh content or when fetching rapidly-changing sources.

  - `BetaWebSearchTool20260318 object`

    - `type: "web_search_20260318"`

    - `name: "web_search"`

      Name of the tool.

      This is how the tool will be called by the model and in `tool_use` blocks.

    - `allowed_callers: optional array of "direct" or "code_execution_20250825" or "code_execution_20260120" or "code_execution_20260521"`

      - `"direct"`

      - `"code_execution_20250825"`

      - `"code_execution_20260120"`

      - `"code_execution_20260521"`

    - `allowed_domains: optional array of string or null`

      If provided, only these domains will be included in results. Cannot be used alongside `blocked_domains`.

    - `blocked_domains: optional array of string or null`

      If provided, these domains will never appear in results. Cannot be used alongside `allowed_domains`.

    - `cache_control: optional BetaCacheControlEphemeral or null`

      Create a cache control breakpoint at this content block.

    - `defer_loading: optional boolean`

      If true, tool will not be included in initial system prompt. Only loaded when returned via tool_reference from tool search.

    - `max_uses: optional number or null`

      Maximum number of times the tool can be used in the API request.

      minimum: 1

    - `response_inclusion: optional "full" or "excluded"`

      How this tool's result blocks appear in the API response when the result was consumed by a completed code_execution call in the same turn. 'full' returns the complete content (default). 'excluded' drops the nested server_tool_use and result block pair entirely. Results from direct calls, or from code_execution calls that paused before completing, are always returned in full so they can be sent back on the next turn.

      - `"full"`

      - `"excluded"`

    - `strict: optional boolean`

      When true, guarantees schema validation on tool names and inputs

    - `user_location: optional BetaUserLocation or null`

      Parameters for the user's location. Used to provide more relevant search results.

  - `BetaWebFetchTool20260318 object`

    - `type: "web_fetch_20260318"`

    - `name: "web_fetch"`

      Name of the tool.

      This is how the tool will be called by the model and in `tool_use` blocks.

    - `allowed_callers: optional array of "direct" or "code_execution_20250825" or "code_execution_20260120" or "code_execution_20260521"`

      - `"direct"`

      - `"code_execution_20250825"`

      - `"code_execution_20260120"`

      - `"code_execution_20260521"`

    - `allowed_domains: optional array of string or null`

      List of domains to allow fetching from

    - `blocked_domains: optional array of string or null`

      List of domains to block fetching from

    - `cache_control: optional BetaCacheControlEphemeral or null`

      Create a cache control breakpoint at this content block.

    - `citations: optional BetaCitationsConfigParam or null`

      Citations configuration for fetched documents. Citations are disabled by default.

    - `defer_loading: optional boolean`

      If true, tool will not be included in initial system prompt. Only loaded when returned via tool_reference from tool search.

    - `max_content_tokens: optional number or null`

      Maximum number of tokens used by including web page text content in the context. The limit is approximate and does not apply to binary content such as PDFs.

      minimum: 1

    - `max_uses: optional number or null`

      Maximum number of times the tool can be used in the API request.

      minimum: 1

    - `response_inclusion: optional "full" or "excluded"`

      How this tool's result blocks appear in the API response when the result was consumed by a completed code_execution call in the same turn. 'full' returns the complete content (default). 'excluded' drops the nested server_tool_use and result block pair entirely. Results from direct calls, or from code_execution calls that paused before completing, are always returned in full so they can be sent back on the next turn.

      - `"full"`

      - `"excluded"`

    - `strict: optional boolean`

      When true, guarantees schema validation on tool names and inputs

    - `url_sources: optional BetaWebFetchURLSources or null`

      Which sources contribute to the set of URLs the tool may fetch. Omitted means every source.

    - `use_cache: optional boolean`

      Whether to use cached content. Set to false to bypass the cache and fetch fresh content. Only set to false when the user explicitly requests fresh content or when fetching rapidly-changing sources.

  - `BetaAdvisorTool20260301 object`

    - `type: "advisor_20260301"`

    - `model: Model`

      The model that will complete your prompt.

      See [models](https://docs.anthropic.com/en/docs/models-overview) for additional details and options.

      - `"claude-opus-5-6"`

        Powerful intelligence for coding, knowledge work, and long-running agents

      - `"claude-sonnet-5-6"`

        Efficient model for coding and agents

      - `"claude-fable-5-2"`

        Built for the most ambitious work in coding, enterprise workflows, and the sciences

      - `"claude-mythos-5-2"`

        Built for the most demanding cybersecurity and life sciences research, available through verification programs

      - `"claude-haiku-5-5"`

        Fastest model for high-volume, real-time tasks

      - `"claude-sonnet-5-5"`

        Efficient model for coding and agents

      - `"claude-fable-5-1"`

        Frontier intelligence for ambitious tasks across coding, scientific discovery, and enterprise workflows

      - `"claude-opus-5-5"`

        Powerful intelligence for coding, knowledge work, and long-running agents

      - `"claude-mythos-5-1"`

        Our most capable model for cybersecurity and biology research, available through trusted access programs

      - `"claude-sonnet-5"`

        Efficient model for coding and agents

      - `"claude-fable-5"`

        Next generation of intelligence for the hardest knowledge work and coding problems

      - `"claude-mythos-5"`

        Most capable model for cybersecurity and biology research

      - `"claude-opus-5"`

        Powerful intelligence for long-running agents and coding

      - `"claude-opus-4-8"`

        Powerful intelligence for long-running agents and coding

      - `"claude-opus-4-7"`

        Powerful intelligence for long-running agents and coding

      - `"claude-opus-4-6"`

        Powerful intelligence for long-running agents and coding

      - `"claude-sonnet-4-6"`

        Best combination of speed and intelligence

      - `"claude-haiku-4-5"`

      - `"claude-haiku-4-5-20251001"`

      - `"claude-opus-4-5"`

        **Deprecated**: Will reach end-of-life on January 22, 2027. Please migrate to claude-opus-5-5. Visit https://docs.anthropic.com/en/docs/resources/model-deprecations for more information.

        Powerful intelligence for long-running agents and coding

      - `"claude-opus-4-5-20251101"`

        **Deprecated**: Will reach end-of-life on January 22, 2027. Please migrate to claude-opus-5-5. Visit https://docs.anthropic.com/en/docs/resources/model-deprecations for more information.

        Powerful intelligence for long-running agents and coding

      - `string`

    - `name: "advisor"`

      Name of the tool.

      This is how the tool will be called by the model and in `tool_use` blocks.

    - `allowed_callers: optional array of "direct" or "code_execution_20250825" or "code_execution_20260120" or "code_execution_20260521"`

      - `"direct"`

      - `"code_execution_20250825"`

      - `"code_execution_20260120"`

      - `"code_execution_20260521"`

    - `cache_control: optional BetaCacheControlEphemeral or null`

      Create a cache control breakpoint at this content block.

    - `caching: optional BetaCacheControlEphemeral or null`

      Caching for the advisor's own prompt. When set, each advisor call writes a cache entry at the given TTL so subsequent calls in the same conversation read the stable prefix. When omitted, the advisor prompt is not cached.

    - `defer_loading: optional boolean`

      If true, tool will not be included in initial system prompt. Only loaded when returned via tool_reference from tool search.

    - `max_tokens: optional number or null`

      Bounds the advisor's total output (thinking + text) per call. When the advisor hits this cap, the returned advisor_result or advisor_redacted_result block carries stop_reason='max_tokens', and a truncation note is appended to the advice text the worker model sees (inside the encrypted blob in redacted mode). When set, the API also passes the advisor its remaining-token budget, so the advisor shapes its output toward the cap. When omitted, the advisor model's default output cap applies and the API doesn't pass a budget.

      minimum: 1024

    - `max_uses: optional number or null`

      Maximum number of times the tool can be used in the API request.

      minimum: 1

    - `strict: optional boolean`

      When true, guarantees schema validation on tool names and inputs

  - `BetaToolSearchToolBM25_20251119 object`

    - `type: "tool_search_tool_bm25_20251119" or "tool_search_tool_bm25"`

      - `"tool_search_tool_bm25_20251119"`

      - `"tool_search_tool_bm25"`

    - `name: "tool_search_tool_bm25"`

      Name of the tool.

      This is how the tool will be called by the model and in `tool_use` blocks.

    - `allowed_callers: optional array of "direct" or "code_execution_20250825" or "code_execution_20260120" or "code_execution_20260521"`

      - `"direct"`

      - `"code_execution_20250825"`

      - `"code_execution_20260120"`

      - `"code_execution_20260521"`

    - `cache_control: optional BetaCacheControlEphemeral or null`

      Create a cache control breakpoint at this content block.

    - `defer_loading: optional boolean`

      If true, tool will not be included in initial system prompt. Only loaded when returned via tool_reference from tool search.

    - `strict: optional boolean`

      When true, guarantees schema validation on tool names and inputs

  - `BetaToolSearchToolRegex20251119 object`

    - `type: "tool_search_tool_regex_20251119" or "tool_search_tool_regex"`

      - `"tool_search_tool_regex_20251119"`

      - `"tool_search_tool_regex"`

    - `name: "tool_search_tool_regex"`

      Name of the tool.

      This is how the tool will be called by the model and in `tool_use` blocks.

    - `allowed_callers: optional array of "direct" or "code_execution_20250825" or "code_execution_20260120" or "code_execution_20260521"`

      - `"direct"`

      - `"code_execution_20250825"`

      - `"code_execution_20260120"`

      - `"code_execution_20260521"`

    - `cache_control: optional BetaCacheControlEphemeral or null`

      Create a cache control breakpoint at this content block.

    - `defer_loading: optional boolean`

      If true, tool will not be included in initial system prompt. Only loaded when returned via tool_reference from tool search.

    - `strict: optional boolean`

      When true, guarantees schema validation on tool names and inputs

  - `BetaMCPToolset object`

    Configuration for a group of tools from an MCP server.

    Allows configuring enabled status and defer_loading for all tools
    from an MCP server, with optional per-tool overrides.

    - `type: "mcp_toolset"`

    - `mcp_server_name: string`

      Name of the MCP server to configure tools for

      minLength: 1, maxLength: 255

    - `cache_control: optional BetaCacheControlEphemeral or null`

      Create a cache control breakpoint at this content block.

    - `configs: optional map[BetaMCPToolConfig] or null`

      Configuration overrides for specific tools, keyed by tool name

      - `defer_loading: optional boolean`

      - `enabled: optional boolean`

    - `default_config: optional BetaMCPToolDefaultConfig`

      Default configuration applied to all tools from this server

      - `defer_loading: optional boolean`

      - `enabled: optional boolean`

    - `tools: optional array of BetaMCPToolParam or null`

      The server's tool listing, pinned: when present, the server is not asked for its tools before sampling and exactly these entries, with `default_config` and `configs` applied, are the toolset's tools. Copy it from the `mcp_tool_listing` block of an earlier response.

      - `input_schema: map[unknown]`

        The tool's input schema as the MCP server lists it, verbatim.

      - `name: string`

        The tool's name as the MCP server lists it (not prefixed with the server name).

        minLength: 1

      - `description: optional string or null`

        The tool's description as the MCP server lists it.

  - `BetaWaitTool20261101 object`

    The tool that the model calls when it has nothing to do until a running
    tool call has a result.

    Declare it from the first request of a conversation, so that `tools` does not
    change midway. A request must declare it once `messages` holds a `tool_result`
    whose `status` is `running`, or a later result for the same call.

    The API does not wait. After a `wait` call, send your next request when a
    result is ready, or when any `timeout_seconds` in the `wait` call's input or
    your `max_wait_seconds` has passed. In that request, answer the `wait` call
    with a `tool_result` of its own, and send each ready result as a `tool_result`
    with the `tool_use_id` of the call that it belongs to.

    - `type: "wait_20261101"`

    - `name: "wait"`

      Name of the tool.

      This is how the tool will be called by the model and in `tool_use` blocks.

    - `cache_control: optional BetaCacheControlEphemeral or null`

      Create a cache control breakpoint at this content block.

    - `max_wait_seconds: optional number`

      The longest that one wait may last, in seconds. The model is told this limit. The API does not enforce it, so your code must end the wait.

      minimum: 1, maximum: 86400

### Beta Resumption Available

- `BetaResumptionAvailable object`

  This stop has a token.

  - `type: "available"`

    default: available

  - `token: string`

    Opaque token that continues the turn. Send the request again with the response's content at the end of `messages` in an `assistant` message, and `resumption` set to `{"type": "enabled", "token": "..."}`, using this value as the token.

    Store the token and send it back unchanged, within 24 hours. It can be far larger than the rest of the response, and its size and encoding can change.

### Beta Resumption Available On Other Model

- `BetaResumptionAvailableOnOtherModel object`

  This refusal has a token for another model.

  - `type: "available_on_other_model"`

    default: available_on_other_model

  - `token: string`

    Opaque token that lets another model take over the turn. Send the request again with `model` set to a permitted fallback target of the model that refused, without `fallbacks`, and with `resumption` set to `{"type": "enabled", "token": "..."}`, using this value as the token. To continue the turn, end `messages` in all of the complete blocks of the turn. To start again, send none of them. The token expires 5 minutes after the refusal.

### Beta Resumption Disabled

- `BetaResumptionDisabled object`

  End the response at a limit.

  - `type: "disabled"`

### Beta Resumption Enabled

- `BetaResumptionEnabled object`

  Pause the turn at a limit.

  - `type: "enabled"`

  - `token: optional string or null`

    The token in `stop_details.resumption` of the response that this request continues.

### Beta Resumption Param

- `BetaResumptionParam = BetaResumptionEnabled or BetaResumptionDisabled`

  - `BetaResumptionEnabled object`

    Pause the turn at a limit.

    - `type: "enabled"`

    - `token: optional string or null`

      The token in `stop_details.resumption` of the response that this request continues.

  - `BetaResumptionDisabled object`

    End the response at a limit.

    - `type: "disabled"`

### Beta Resumption Request Changed Error Details

- `BetaResumptionRequestChangedErrorDetails object`

  - `error_code: "resumption_request_changed"`

### Beta Resumption Token Check Unavailable Error Details

- `BetaResumptionTokenCheckUnavailableErrorDetails object`

  - `error_code: "resumption_token_check_unavailable"`

### Beta Resumption Token Invalid Error Details

- `BetaResumptionTokenInvalidErrorDetails object`

  - `error_code: "resumption_token_invalid"`

### Beta Resumption Token Required Error Details

- `BetaResumptionTokenRequiredErrorDetails object`

  - `error_code: "resumption_token_required"`

### Beta Resumption Token Unusable Error Details

- `BetaResumptionTokenUnusableErrorDetails object`

  - `error_code: "resumption_token_unusable"`

### Beta Resumption Unavailable

- `BetaResumptionUnavailable object`

  This stop has no token.

  - `type: "unavailable"`

    default: unavailable

### Beta Schema Enforcement Failed Stop Details

- `BetaSchemaEnforcementFailedStopDetails object`

  The model's output didn't match your schema.

  - `type: "schema_enforcement_failed"`

    default: schema_enforcement_failed

### Beta Search Result Block Param

- `BetaSearchResultBlockParam object`

  - `type: "search_result"`

  - `content: array of BetaTextBlockParam`

    - `type: "text"`

    - `text: string`

      minLength: 1

    - `cache_control: optional BetaCacheControlEphemeral or null`

      Create a cache control breakpoint at this content block.

      - `type: "ephemeral"`

      - `ttl: optional "5m" or "1h"`

        The time-to-live for the cache control breakpoint.

        This may be one the following values:

        - `5m`: 5 minutes
        - `1h`: 1 hour

        Defaults to `5m`. See [prompt caching pricing](https://platform.claude.com/docs/en/build-with-claude/prompt-caching?sdk=http) for details.

        - `"5m"`

        - `"1h"`

    - `citations: optional array of BetaTextCitationParam or null`

      - `BetaCitationCharLocationParam object`

        - `type: "char_location"`

        - `cited_text: string`

        - `document_index: number`

          minimum: 0

        - `document_title: string or null`

          minLength: 1, maxLength: 500

        - `end_char_index: number`

        - `start_char_index: number`

          minimum: 0

      - `BetaCitationPageLocationParam object`

        - `type: "page_location"`

        - `cited_text: string`

        - `document_index: number`

          minimum: 0

        - `document_title: string or null`

          minLength: 1, maxLength: 500

        - `end_page_number: number`

        - `start_page_number: number`

          minimum: 1

      - `BetaCitationContentBlockLocationParam object`

        - `type: "content_block_location"`

        - `cited_text: string`

          The full text of the cited block range, concatenated.

          Always equals the contents of `content[start_block_index:end_block_index]` joined together. The text block is the minimal citable unit; this field is never a substring of a single block. Not counted toward output tokens, and not counted toward input tokens when sent back in subsequent turns.

        - `document_index: number`

          minimum: 0

        - `document_title: string or null`

          minLength: 1, maxLength: 500

        - `end_block_index: number`

          Exclusive 0-based end index of the cited block range in the source's `content` array.

          Always greater than `start_block_index`; a single-block citation has `end_block_index = start_block_index + 1`.

        - `start_block_index: number`

          0-based index of the first cited block in the source's `content` array.

          minimum: 0

      - `BetaCitationWebSearchResultLocationParam object`

        - `type: "web_search_result_location"`

        - `cited_text: string`

        - `encrypted_index: string`

        - `title: string or null`

          minLength: 1, maxLength: 512

        - `url: string`

          minLength: 1

      - `BetaCitationSearchResultLocationParam object`

        - `type: "search_result_location"`

        - `cited_text: string`

          The full text of the cited block range, concatenated.

          Always equals the contents of `content[start_block_index:end_block_index]` joined together. The text block is the minimal citable unit; this field is never a substring of a single block. Not counted toward output tokens, and not counted toward input tokens when sent back in subsequent turns.

        - `end_block_index: number`

          Exclusive 0-based end index of the cited block range in the source's `content` array.

          Always greater than `start_block_index`; a single-block citation has `end_block_index = start_block_index + 1`.

        - `search_result_index: number`

          0-based index of the cited search result among all `search_result` content blocks in the request, in the order they appear across messages and tool results.

          Counted separately from `document_index`; server-side web search results are not included in this count.

          minimum: 0

        - `source: string`

        - `start_block_index: number`

          0-based index of the first cited block in the source's `content` array.

          minimum: 0

        - `title: string or null`

  - `source: string`

  - `title: string`

  - `cache_control: optional BetaCacheControlEphemeral or null`

    Create a cache control breakpoint at this content block.

  - `citations: optional BetaCitationsConfigParam`

    - `enabled: optional boolean`

### Beta Server Timeout Stop Details

- `BetaServerTimeoutStopDetails object`

  The response reached the server timeout.

  - `type: "server_timeout"`

    default: server_timeout

  - `resumption: BetaStopDetailsResumption`

    Whether this stop has a token.

    - `BetaResumptionAvailable object`

      This stop has a token.

      - `type: "available"`

        default: available

      - `token: string`

        Opaque token that continues the turn. Send the request again with the response's content at the end of `messages` in an `assistant` message, and `resumption` set to `{"type": "enabled", "token": "..."}`, using this value as the token.

        Store the token and send it back unchanged, within 24 hours. It can be far larger than the rest of the response, and its size and encoding can change.

    - `BetaResumptionUnavailable object`

      This stop has no token.

      - `type: "unavailable"`

        default: unavailable

### Beta Server Tool Caller

- `BetaServerToolCaller object`

  Tool invocation generated by a server-side tool.

  - `type: "code_execution_20250825"`

  - `tool_id: string`

    pattern: ^srvtoolu_[a-zA-Z0-9_]+$

### Beta Server Tool Caller 20260120

- `BetaServerToolCaller20260120 object`

  - `type: "code_execution_20260120"`

  - `tool_id: string`

    pattern: ^srvtoolu_[a-zA-Z0-9_]+$

### Beta Server Tool Usage

- `BetaServerToolUsage object`

  - `web_fetch_requests: number`

    The number of web fetch tool requests.

    default: 0, minimum: 0

  - `web_search_requests: number`

    The number of web search tool requests.

    default: 0, minimum: 0

### Beta Server Tool Use Block

- `BetaServerToolUseBlock object`

  - `type: "server_tool_use"`

    default: server_tool_use

  - `id: string`

    pattern: ^srvtoolu_[a-zA-Z0-9_]+$

  - `input: map[unknown]`

  - `name: "advisor" or "web_search" or "web_fetch" or 5 more`

    - `"advisor"`

    - `"web_search"`

    - `"web_fetch"`

    - `"code_execution"`

    - `"bash_code_execution"`

    - `"text_editor_code_execution"`

    - `"tool_search_tool_regex"`

    - `"tool_search_tool_bm25"`

  - `caller: optional BetaDirectCaller or BetaServerToolCaller or BetaServerToolCaller20260120`

    - `BetaDirectCaller object`

      Tool invocation directly from the model.

      - `type: "direct"`

    - `BetaServerToolCaller object`

      Tool invocation generated by a server-side tool.

      - `type: "code_execution_20250825"`

      - `tool_id: string`

        pattern: ^srvtoolu_[a-zA-Z0-9_]+$

    - `BetaServerToolCaller20260120 object`

      - `type: "code_execution_20260120"`

      - `tool_id: string`

        pattern: ^srvtoolu_[a-zA-Z0-9_]+$

### Beta Server Tool Use Block Param

- `BetaServerToolUseBlockParam object`

  - `type: "server_tool_use"`

  - `id: string`

    pattern: ^srvtoolu_[a-zA-Z0-9_]+$

  - `input: map[unknown]`

  - `name: "advisor" or "web_search" or "web_fetch" or 5 more`

    - `"advisor"`

    - `"web_search"`

    - `"web_fetch"`

    - `"code_execution"`

    - `"bash_code_execution"`

    - `"text_editor_code_execution"`

    - `"tool_search_tool_regex"`

    - `"tool_search_tool_bm25"`

  - `cache_control: optional BetaCacheControlEphemeral or null`

    Create a cache control breakpoint at this content block.

    - `type: "ephemeral"`

    - `ttl: optional "5m" or "1h"`

      The time-to-live for the cache control breakpoint.

      This may be one the following values:

      - `5m`: 5 minutes
      - `1h`: 1 hour

      Defaults to `5m`. See [prompt caching pricing](https://platform.claude.com/docs/en/build-with-claude/prompt-caching?sdk=http) for details.

      - `"5m"`

      - `"1h"`

  - `caller: optional BetaDirectCaller or BetaServerToolCaller or BetaServerToolCaller20260120`

    - `BetaDirectCaller object`

      Tool invocation directly from the model.

      - `type: "direct"`

    - `BetaServerToolCaller object`

      Tool invocation generated by a server-side tool.

      - `type: "code_execution_20250825"`

      - `tool_id: string`

        pattern: ^srvtoolu_[a-zA-Z0-9_]+$

    - `BetaServerToolCaller20260120 object`

      - `type: "code_execution_20260120"`

      - `tool_id: string`

        pattern: ^srvtoolu_[a-zA-Z0-9_]+$

### Beta Signature Delta

- `BetaSignatureDelta object`

  - `type: "signature_delta"`

    default: signature_delta

  - `signature: string`

    The `signature` for this thinking block: an opaque value used to verify that the block was generated by Claude when it is passed back to the API. Delivered in a `signature_delta` event just before the block's `content_block_stop` event.

### Beta Skill Params

- `BetaSkillParams object`

  Specification for a skill to be loaded in a container.

  - `type: "anthropic" or "custom"`

    Type of skill - either 'anthropic' (built-in) or 'custom' (user-defined)

    - `"anthropic"`

    - `"custom"`

  - `skill_id: string`

    Skill ID

    minLength: 1, maxLength: 64

  - `version: optional string`

    Skill version or 'latest' for most recent version

    minLength: 1, maxLength: 64

### Beta Stop Details

- `BetaStopDetails = BetaRefusalStopDetails or BetaPauseStopDetails or BetaMaxTokensStopDetails or 7 more`

  - `BetaRefusalStopDetails object`

    Structured information about a refusal.

    - `type: "refusal"`

      default: refusal

    - `category: "cyber" or "bio" or "frontier_llm" or 3 more or null`

      The policy category that triggered the refusal.

      `null` when the refusal doesn't map to a named category.

      - `"cyber"`

        The request could enable cyber harm, such as malware or exploit development. Benign cybersecurity work can also trigger this category.

      - `"bio"`

        The request could enable biological harm, such as dangerous lab methods. Beneficial life sciences work can also trigger this category.

      - `"frontier_llm"`

        The request may involve work that could speed up frontier AI development. Adjacent AI research work can also trigger this category.

      - `"reasoning_extraction"`

        The request asks the model to reproduce its internal reasoning in the response text. To get reasoning in a structured form instead, use [adaptive thinking](https://platform.claude.com/docs/en/build-with-claude/adaptive-thinking?sdk=http).

      - `"general_harms"`

        The request could be related to an area that was determined as harmful. Benign work might sometimes trigger this category.

      - `"cryptanalysis"`

        The request could help with research aimed at breaking widely used cryptography deployed in real-world systems, including legacy or deprecated schemes, or at solving the math problems that this cryptography relies on. Benign math and cybersecurity work can also trigger this category.

    - `explanation: string or null`

      Human-readable explanation of the refusal.

      This text is not guaranteed to be stable. `null` when no explanation is available for the category.

    - `fallback_credit_token: string or null`

      Opaque code that refunds the cache-miss cost when retrying this refused
      request on the fallback model. Pass it as `fallback_credit_token` on the
      retry request. Expires 5 minutes after the refusal.

      The retry is sent either with the same request body (`system`, `messages`,
      `tools`, and other render-shaping fields), or with the same body plus one
      appended `assistant` message whose content is the partial text (with any
      trailing whitespace stripped from the final text block) and paired
      server-tool blocks from this refusal — which also authorizes that
      appended turn as an assistant-prefill continuation on models that otherwise
      disallow prefill. A token minted mid-server-tool-loop whose partial content
      was continuable may only be redeemed the second way — if a same-body retry
      is rejected with a 400 saying the token must be redeemed by continuing the
      partial response, retry the second way instead. Either way: same workspace,
      same platform; a mismatch is a 400. Resending a token for an already-warm
      prefix is permitted but yields no additional credit.

      `null` when the refused model isn't eligible for a fallback credit.

    - `fallback_has_prefill_claim: boolean or null`

      Whether the accompanying `fallback_credit_token` may be redeemed with the
      appended-assistant retry form. Only set when `fallback_credit_token` is
      present.

      `true`: retry by resending the same request body plus one appended
      `assistant` message whose content is this response's `content` with any
      trailing whitespace stripped from the final text block and unpaired
      `tool_use` blocks omitted (the same appended-turn shape described on
      `fallback_credit_token`), with the token attached. `false`: retry by
      resending the original request body unchanged, with the token attached —
      the appended-assistant form is not available for this refusal (no
      continuable partial content, or the request uses `output_format` or a
      `tool_choice` that forces tool use). One exception: when the request used
      `output_format` or a forced `tool_choice` and the refusal arrived after
      server tools (including MCP connector tools) had already executed, the
      token may not be redeemable by either retry form; if the exact-body retry
      is then rejected with a 400 saying the token must be redeemed by
      continuing the partial response, discard the token and retry without it.

      Advisory: if an appended-assistant retry is rejected with a 400 despite
      `true`, fall back to resending the original request body with the token.

    - `recommended_model: string or null`

      The server's suggested retry target for this refusal. Populated when a fallback attempt could not be made (the fallback model's rate limit was exhausted, or it was overloaded); names the fallback model the caller can retry directly. Null otherwise.

    - `resumption: BetaRefusalStopDetailsResumption or null`

      Whether another model can take over the turn with a token. `null` when the request does not enable `resumption`. When it is set, `fallback_credit_token` and `fallback_has_prefill_claim` are `null`.

      - `BetaResumptionAvailableOnOtherModel object`

        This refusal has a token for another model.

        - `type: "available_on_other_model"`

          default: available_on_other_model

        - `token: string`

          Opaque token that lets another model take over the turn. Send the request again with `model` set to a permitted fallback target of the model that refused, without `fallbacks`, and with `resumption` set to `{"type": "enabled", "token": "..."}`, using this value as the token. To continue the turn, end `messages` in all of the complete blocks of the turn. To start again, send none of them. The token expires 5 minutes after the refusal.

      - `BetaResumptionUnavailable object`

        This stop has no token.

        - `type: "unavailable"`

          default: unavailable

  - `BetaPauseStopDetails object`

    The server paused the turn. The caller continues it by sending the request again with the response's content at the end of `messages` in an `assistant` message. That request also sends the token, or disables `resumption`.

    - `type: "pause_turn"`

      default: pause_turn

    - `resumption: BetaStopDetailsResumption`

      Whether this stop has a token.

      - `BetaResumptionAvailable object`

        This stop has a token.

        - `type: "available"`

          default: available

        - `token: string`

          Opaque token that continues the turn. Send the request again with the response's content at the end of `messages` in an `assistant` message, and `resumption` set to `{"type": "enabled", "token": "..."}`, using this value as the token.

          Store the token and send it back unchanged, within 24 hours. It can be far larger than the rest of the response, and its size and encoding can change.

      - `BetaResumptionUnavailable object`

        This stop has no token.

  - `BetaMaxTokensStopDetails object`

    The response reached `max_tokens`.

    - `type: "max_tokens"`

      default: max_tokens

    - `resumption: BetaStopDetailsResumption`

      Whether this stop has a token.

  - `BetaServerTimeoutStopDetails object`

    The response reached the server timeout.

    - `type: "server_timeout"`

      default: server_timeout

    - `resumption: BetaStopDetailsResumption`

      Whether this stop has a token.

  - `BetaEndTurnStopDetails object`

    The model reached a natural stopping point.

    - `type: "end_turn"`

      default: end_turn

  - `BetaToolUseStopDetails object`

    The model called one or more tools.

    - `type: "tool_use"`

      default: tool_use

  - `BetaStopSequenceStopDetails object`

    The model wrote a stop sequence.

    - `type: "stop_sequence"`

      default: stop_sequence

  - `BetaCompactionStopDetails object`

    The server compacted the conversation.

    - `type: "compaction"`

      default: compaction

  - `BetaModelContextWindowExceededStopDetails object`

    The turn filled the model's context window.

    - `type: "model_context_window_exceeded"`

      default: model_context_window_exceeded

  - `BetaSchemaEnforcementFailedStopDetails object`

    The model's output didn't match your schema.

    - `type: "schema_enforcement_failed"`

      default: schema_enforcement_failed

### Beta Stop Details Resumption

- `BetaStopDetailsResumption = BetaResumptionAvailable or BetaResumptionUnavailable`

  - `BetaResumptionAvailable object`

    This stop has a token.

    - `type: "available"`

      default: available

    - `token: string`

      Opaque token that continues the turn. Send the request again with the response's content at the end of `messages` in an `assistant` message, and `resumption` set to `{"type": "enabled", "token": "..."}`, using this value as the token.

      Store the token and send it back unchanged, within 24 hours. It can be far larger than the rest of the response, and its size and encoding can change.

  - `BetaResumptionUnavailable object`

    This stop has no token.

    - `type: "unavailable"`

      default: unavailable

### Beta Stop Reason

- `BetaStopReason = "end_turn" or "max_tokens" or "stop_sequence" or 7 more`

  - `"end_turn"`

  - `"max_tokens"`

  - `"stop_sequence"`

  - `"tool_use"`

  - `"pause_turn"`

  - `"server_timeout"`

  - `"compaction"`

  - `"refusal"`

  - `"model_context_window_exceeded"`

  - `"schema_enforcement_failed"`

### Beta Stop Sequence Stop Details

- `BetaStopSequenceStopDetails object`

  The model wrote a stop sequence.

  - `type: "stop_sequence"`

    default: stop_sequence

### Beta Summarize Compaction

- `BetaSummarizeCompaction object`

  Compact the whole conversation and return a signed `compaction` block,
  alone, that a later request sends back first in `messages`, in place of
  the messages it summarizes. There is no trigger and no pause flag: sending
  the parameter compacts, and nothing is sampled after the block.

  The summarization prompt is the server's own unless `instructions` are
  given, which then replace it for this request; a value that is empty or
  only whitespace counts as absent.

  - `type: "summarize"`

  - `instructions: optional string or null`

    Replaces the server's default summarization prompt for this request. An empty or whitespace-only value counts as absent.

    maxLength: 16384

### Beta System Message Output Config

- `BetaSystemMessageOutputConfig object`

  Per-message output configuration on a role:"system" input message.

  Fields here apply per-turn; `format` remains top-level only. An
  empty `{}` is accepted on a message that carries content; a message
  with neither content nor output_config fields is rejected.

  - `effort: optional "low" or "medium" or "high" or 2 more or null`

    How much effort the model should put into its response. Higher effort levels may result in more thorough analysis but take longer.

    Valid values are `low`, `medium`, `high`, `xhigh`, or `max`.

    - `"low"`

    - `"medium"`

    - `"high"`

    - `"xhigh"`

    - `"max"`

### Beta System Message Param

- `BetaSystemMessageParam object`

  - `role: "system"`

  - `clear_at: optional "next_user_message" or "never" or null`

    How long this system message's text stays in front of the model. `"never"` (the default) renders it on every request that includes it. `"next_user_message"` renders it only for the user turn it follows: once a later `role: "user"` message exists in `messages` the message stays in the array (send it unchanged) but is no longer shown to the model. Only permitted on `role: "system"` messages.

    - `"next_user_message"`

    - `"never"`

  - `content: optional string or array of BetaTextBlockParam or BetaRequestToolAdditionBlock or BetaRequestToolRemovalBlock`

    - `string`

    - `Blocks = array of BetaTextBlockParam or BetaRequestToolAdditionBlock or BetaRequestToolRemovalBlock`

      - `BetaTextBlockParam object`

        - `type: "text"`

        - `text: string`

          minLength: 1

        - `cache_control: optional BetaCacheControlEphemeral or null`

          Create a cache control breakpoint at this content block.

          - `type: "ephemeral"`

          - `ttl: optional "5m" or "1h"`

            The time-to-live for the cache control breakpoint.

            This may be one the following values:

            - `5m`: 5 minutes
            - `1h`: 1 hour

            Defaults to `5m`. See [prompt caching pricing](https://platform.claude.com/docs/en/build-with-claude/prompt-caching?sdk=http) for details.

            - `"5m"`

            - `"1h"`

        - `citations: optional array of BetaTextCitationParam or null`

          - `BetaCitationCharLocationParam object`

            - `type: "char_location"`

            - `cited_text: string`

            - `document_index: number`

              minimum: 0

            - `document_title: string or null`

              minLength: 1, maxLength: 500

            - `end_char_index: number`

            - `start_char_index: number`

              minimum: 0

          - `BetaCitationPageLocationParam object`

            - `type: "page_location"`

            - `cited_text: string`

            - `document_index: number`

              minimum: 0

            - `document_title: string or null`

              minLength: 1, maxLength: 500

            - `end_page_number: number`

            - `start_page_number: number`

              minimum: 1

          - `BetaCitationContentBlockLocationParam object`

            - `type: "content_block_location"`

            - `cited_text: string`

              The full text of the cited block range, concatenated.

              Always equals the contents of `content[start_block_index:end_block_index]` joined together. The text block is the minimal citable unit; this field is never a substring of a single block. Not counted toward output tokens, and not counted toward input tokens when sent back in subsequent turns.

            - `document_index: number`

              minimum: 0

            - `document_title: string or null`

              minLength: 1, maxLength: 500

            - `end_block_index: number`

              Exclusive 0-based end index of the cited block range in the source's `content` array.

              Always greater than `start_block_index`; a single-block citation has `end_block_index = start_block_index + 1`.

            - `start_block_index: number`

              0-based index of the first cited block in the source's `content` array.

              minimum: 0

          - `BetaCitationWebSearchResultLocationParam object`

            - `type: "web_search_result_location"`

            - `cited_text: string`

            - `encrypted_index: string`

            - `title: string or null`

              minLength: 1, maxLength: 512

            - `url: string`

              minLength: 1

          - `BetaCitationSearchResultLocationParam object`

            - `type: "search_result_location"`

            - `cited_text: string`

              The full text of the cited block range, concatenated.

              Always equals the contents of `content[start_block_index:end_block_index]` joined together. The text block is the minimal citable unit; this field is never a substring of a single block. Not counted toward output tokens, and not counted toward input tokens when sent back in subsequent turns.

            - `end_block_index: number`

              Exclusive 0-based end index of the cited block range in the source's `content` array.

              Always greater than `start_block_index`; a single-block citation has `end_block_index = start_block_index + 1`.

            - `search_result_index: number`

              0-based index of the cited search result among all `search_result` content blocks in the request, in the order they appear across messages and tool results.

              Counted separately from `document_index`; server-side web search results are not included in this count.

              minimum: 0

            - `source: string`

            - `start_block_index: number`

              0-based index of the first cited block in the source's `content` array.

              minimum: 0

            - `title: string or null`

      - `BetaRequestToolAdditionBlock object`

        Mid-conversation directive to make a tool available.

        `tool` is a reference to a tool (or MCP toolset) declared in the
        request's `tools`. Under the `inline-tools-2026-09-15` beta it may
        instead be a reference to a tool defined earlier in `messages`, or a
        `tool_definition` object that carries an inline tool definition in
        `definition` (the same object a `tools` entry holds). An `mcp_toolset`
        definition also requires `mcp-client-2026-09-15` or a later MCP beta. The tool is
        offered to the model from this point in the conversation onward.

        - `type: "tool_addition"`

        - `tool: BetaToolChangeToolReference or BetaToolChangeMCPToolReference or BetaToolChangeMCPToolsetReference or BetaToolChangeToolDefinitionParam`

          - `BetaToolChangeToolReference object`

            Reference to a single tool, by the name the model uses to call it: a
            tool declared in `tools` or defined by an earlier `tool_addition`
            block. Does not accept the composed `{server}_{name}` form the server
            assigns to MCP-resolved tools; use `mcp_tool_reference` or
            `mcp_toolset_reference` for those.

            - `type: "tool_reference"`

            - `name: string`

              pattern: ^[a-zA-Z0-9_-]{1,128}$

          - `BetaToolChangeMCPToolReference object`

            Reference to a single MCP tool by its server and remote name; the
            same `server_name`/`name` pair `mcp_tool_use` carries.

            - `type: "mcp_tool_reference"`

            - `name: string`

            - `server_name: string`

          - `BetaToolChangeMCPToolsetReference object`

            Reference to every tool in the named MCP server's toolset.

            - `type: "mcp_toolset_reference"`

            - `server_name: string`

          - `BetaToolChangeToolDefinitionParam object`

            A tool defined by value: `definition` is a `tools` entry (any kind
            `tools` accepts, an MCP toolset included). An `mcp_toolset` given here
            also requires `mcp-client-2026-09-15` or a later MCP beta.

            - `type: "tool_definition"`

            - `definition: BetaToolUnion`

              - `BetaTool object`

                - `type: optional "custom" or null`

                - `input_schema: object`

                  [JSON schema](https://json-schema.org/draft/2020-12) for this tool's input.

                  This defines the shape of the `input` that your tool accepts and that the model will produce.

                  - `type: "object"`

                  - `properties: optional map[unknown] or null`

                  - `required: optional array of string or null`

                - `name: string`

                  Name of the tool.

                  This is how the tool will be called by the model and in `tool_use` blocks.

                  minLength: 1, maxLength: 128, pattern: ^[a-zA-Z0-9_-]{1,128}$

                - `allowed_callers: optional array of "direct" or "code_execution_20250825" or "code_execution_20260120" or "code_execution_20260521"`

                  - `"direct"`

                  - `"code_execution_20250825"`

                  - `"code_execution_20260120"`

                  - `"code_execution_20260521"`

                - `cache_control: optional BetaCacheControlEphemeral or null`

                  Create a cache control breakpoint at this content block.

                - `defer_loading: optional boolean`

                  If true, tool will not be included in initial system prompt. Only loaded when returned via tool_reference from tool search.

                - `description: optional string`

                  Description of what this tool does.

                  Tool descriptions should be as detailed as possible. The more information that the model has about what the tool is and how to use it, the better it will perform. You can use natural language descriptions to reinforce important aspects of the tool input JSON schema.

                - `eager_input_streaming: optional boolean or null`

                  Enable eager input streaming for this tool. When true, tool input parameters will be streamed incrementally as they are generated, and types will be inferred on-the-fly rather than buffering the full JSON output. When false, streaming is disabled for this tool even if the fine-grained-tool-streaming beta is active. When null (default), uses the default behavior based on beta headers.

                - `input_examples: optional array of map[unknown]`

                - `strict: optional boolean`

                  When true, guarantees schema validation on tool names and inputs

              - `BetaToolBash20241022 object`

                - `type: "bash_20241022"`

                - `name: "bash"`

                  Name of the tool.

                  This is how the tool will be called by the model and in `tool_use` blocks.

                - `allowed_callers: optional array of "direct" or "code_execution_20250825" or "code_execution_20260120" or "code_execution_20260521"`

                  - `"direct"`

                  - `"code_execution_20250825"`

                  - `"code_execution_20260120"`

                  - `"code_execution_20260521"`

                - `cache_control: optional BetaCacheControlEphemeral or null`

                  Create a cache control breakpoint at this content block.

                - `defer_loading: optional boolean`

                  If true, tool will not be included in initial system prompt. Only loaded when returned via tool_reference from tool search.

                - `input_examples: optional array of map[unknown]`

                - `strict: optional boolean`

                  When true, guarantees schema validation on tool names and inputs

              - `BetaToolBash20250124 object`

                - `type: "bash_20250124"`

                - `name: "bash"`

                  Name of the tool.

                  This is how the tool will be called by the model and in `tool_use` blocks.

                - `allowed_callers: optional array of "direct" or "code_execution_20250825" or "code_execution_20260120" or "code_execution_20260521"`

                  - `"direct"`

                  - `"code_execution_20250825"`

                  - `"code_execution_20260120"`

                  - `"code_execution_20260521"`

                - `cache_control: optional BetaCacheControlEphemeral or null`

                  Create a cache control breakpoint at this content block.

                - `defer_loading: optional boolean`

                  If true, tool will not be included in initial system prompt. Only loaded when returned via tool_reference from tool search.

                - `input_examples: optional array of map[unknown]`

                - `strict: optional boolean`

                  When true, guarantees schema validation on tool names and inputs

              - `BetaCodeExecutionTool20250522 object`

                - `type: "code_execution_20250522"`

                - `name: "code_execution"`

                  Name of the tool.

                  This is how the tool will be called by the model and in `tool_use` blocks.

                - `allowed_callers: optional array of "direct" or "code_execution_20250825" or "code_execution_20260120" or "code_execution_20260521"`

                  - `"direct"`

                  - `"code_execution_20250825"`

                  - `"code_execution_20260120"`

                  - `"code_execution_20260521"`

                - `cache_control: optional BetaCacheControlEphemeral or null`

                  Create a cache control breakpoint at this content block.

                - `defer_loading: optional boolean`

                  If true, tool will not be included in initial system prompt. Only loaded when returned via tool_reference from tool search.

                - `strict: optional boolean`

                  When true, guarantees schema validation on tool names and inputs

              - `BetaCodeExecutionTool20250825 object`

                - `type: "code_execution_20250825"`

                - `name: "code_execution"`

                  Name of the tool.

                  This is how the tool will be called by the model and in `tool_use` blocks.

                - `allowed_callers: optional array of "direct" or "code_execution_20250825" or "code_execution_20260120" or "code_execution_20260521"`

                  - `"direct"`

                  - `"code_execution_20250825"`

                  - `"code_execution_20260120"`

                  - `"code_execution_20260521"`

                - `cache_control: optional BetaCacheControlEphemeral or null`

                  Create a cache control breakpoint at this content block.

                - `defer_loading: optional boolean`

                  If true, tool will not be included in initial system prompt. Only loaded when returned via tool_reference from tool search.

                - `strict: optional boolean`

                  When true, guarantees schema validation on tool names and inputs

              - `BetaCodeExecutionTool20260120 object`

                A `tools` entry for the code execution tool, version `code_execution_20260120`. It adds REPL state persistence to version `code_execution_20250825`.

                REPL state persistence applies with programmatic tool calling. With it, the Python interpreter state, such as variable bindings, persists across requests that reuse the container.

                See the [code execution tool guide](https://platform.claude.com/docs/en/agents-and-tools/tool-use/code-execution-tool?sdk=http#tool-versions) to learn what each tool version adds.

                - `type: "code_execution_20260120"`

                - `name: "code_execution"`

                  Name of the tool.

                  This is how the tool will be called by the model and in `tool_use` blocks.

                - `allowed_callers: optional array of "direct" or "code_execution_20250825" or "code_execution_20260120" or "code_execution_20260521"`

                  - `"direct"`

                  - `"code_execution_20250825"`

                  - `"code_execution_20260120"`

                  - `"code_execution_20260521"`

                - `cache_control: optional BetaCacheControlEphemeral or null`

                  Create a cache control breakpoint at this content block.

                - `defer_loading: optional boolean`

                  If true, tool will not be included in initial system prompt. Only loaded when returned via tool_reference from tool search.

                - `strict: optional boolean`

                  When true, guarantees schema validation on tool names and inputs

              - `BetaCodeExecutionTool20260521 object`

                Code execution tool with REPL state persistence.

                - `type: "code_execution_20260521"`

                - `name: "code_execution"`

                  Name of the tool.

                  This is how the tool will be called by the model and in `tool_use` blocks.

                - `allowed_callers: optional array of "direct" or "code_execution_20250825" or "code_execution_20260120" or "code_execution_20260521"`

                  - `"direct"`

                  - `"code_execution_20250825"`

                  - `"code_execution_20260120"`

                  - `"code_execution_20260521"`

                - `cache_control: optional BetaCacheControlEphemeral or null`

                  Create a cache control breakpoint at this content block.

                - `defer_loading: optional boolean`

                  If true, tool will not be included in initial system prompt. Only loaded when returned via tool_reference from tool search.

                - `strict: optional boolean`

                  When true, guarantees schema validation on tool names and inputs

              - `BetaBrowserToolset20260801 object`

                The browser toolset: a single `tools[]` entry (carrying no
                `name`) that declares the browser tool family. The model is served
                the family's tool with any members disabled via `configs` removed
                from its schema.

                - `type: "browser_toolset_20260801"`

                - `cache_control: optional BetaCacheControlEphemeral or null`

                  Create a cache control breakpoint at this content block.

                - `configs: optional BetaBrowserToolsetConfigs or null`

                  Sparse per-member overrides, keyed by member name. Absent, null, and {} are equivalent; a member's defaults apply wherever its key is absent.

                  - `type: optional BetaBrowserTypeConfig or null`

                    `type`'s config overrides.

                    - `defer_loading: optional boolean or null`

                      Defer loading for this member. Must resolve to the same value on every enabled member of the toolset.

                    - `enabled: optional boolean or null`

                      Whether this member is offered to the model. Default is per member, per the toolset's documentation. A member whose enabled resolves false is withheld from the served schema.

                  - `close_tab: optional BetaBrowserCloseTabConfig or null`

                    `close_tab`'s config overrides.

                    - `defer_loading: optional boolean or null`

                      Defer loading for this member. Must resolve to the same value on every enabled member of the toolset.

                    - `enabled: optional boolean or null`

                      Whether this member is offered to the model. Default is per member, per the toolset's documentation. A member whose enabled resolves false is withheld from the served schema.

                  - `double_click: optional BetaBrowserDoubleClickConfig or null`

                    `double_click`'s config overrides.

                    - `defer_loading: optional boolean or null`

                      Defer loading for this member. Must resolve to the same value on every enabled member of the toolset.

                    - `enabled: optional boolean or null`

                      Whether this member is offered to the model. Default is per member, per the toolset's documentation. A member whose enabled resolves false is withheld from the served schema.

                  - `file_upload: optional BetaBrowserFileUploadConfig or null`

                    `file_upload`'s config overrides.

                    - `defer_loading: optional boolean or null`

                      Defer loading for this member. Must resolve to the same value on every enabled member of the toolset.

                    - `enabled: optional boolean or null`

                      Whether this member is offered to the model. Default is per member, per the toolset's documentation. A member whose enabled resolves false is withheld from the served schema.

                  - `find: optional BetaBrowserFindConfig or null`

                    `find`'s config overrides.

                    - `defer_loading: optional boolean or null`

                      Defer loading for this member. Must resolve to the same value on every enabled member of the toolset.

                    - `enabled: optional boolean or null`

                      Whether this member is offered to the model. Default is per member, per the toolset's documentation. A member whose enabled resolves false is withheld from the served schema.

                  - `form_input: optional BetaBrowserFormInputConfig or null`

                    `form_input`'s config overrides.

                    - `defer_loading: optional boolean or null`

                      Defer loading for this member. Must resolve to the same value on every enabled member of the toolset.

                    - `enabled: optional boolean or null`

                      Whether this member is offered to the model. Default is per member, per the toolset's documentation. A member whose enabled resolves false is withheld from the served schema.

                  - `get_page_text: optional BetaBrowserGetPageTextConfig or null`

                    `get_page_text`'s config overrides.

                    - `defer_loading: optional boolean or null`

                      Defer loading for this member. Must resolve to the same value on every enabled member of the toolset.

                    - `enabled: optional boolean or null`

                      Whether this member is offered to the model. Default is per member, per the toolset's documentation. A member whose enabled resolves false is withheld from the served schema.

                  - `hold_key: optional BetaBrowserHoldKeyConfig or null`

                    `hold_key`'s config overrides.

                    - `defer_loading: optional boolean or null`

                      Defer loading for this member. Must resolve to the same value on every enabled member of the toolset.

                    - `enabled: optional boolean or null`

                      Whether this member is offered to the model. Default is per member, per the toolset's documentation. A member whose enabled resolves false is withheld from the served schema.

                  - `hover: optional BetaBrowserHoverConfig or null`

                    `hover`'s config overrides.

                    - `defer_loading: optional boolean or null`

                      Defer loading for this member. Must resolve to the same value on every enabled member of the toolset.

                    - `enabled: optional boolean or null`

                      Whether this member is offered to the model. Default is per member, per the toolset's documentation. A member whose enabled resolves false is withheld from the served schema.

                  - `javascript_exec: optional BetaBrowserJavaScriptExecConfig or null`

                    `javascript_exec`'s config overrides.

                    - `defer_loading: optional boolean or null`

                      Defer loading for this member. Must resolve to the same value on every enabled member of the toolset.

                    - `enabled: optional boolean or null`

                      Whether this member is offered to the model. Default is per member, per the toolset's documentation. A member whose enabled resolves false is withheld from the served schema.

                  - `key: optional BetaBrowserKeyConfig or null`

                    `key`'s config overrides.

                    - `defer_loading: optional boolean or null`

                      Defer loading for this member. Must resolve to the same value on every enabled member of the toolset.

                    - `enabled: optional boolean or null`

                      Whether this member is offered to the model. Default is per member, per the toolset's documentation. A member whose enabled resolves false is withheld from the served schema.

                  - `left_click: optional BetaBrowserLeftClickConfig or null`

                    `left_click`'s config overrides.

                    - `defer_loading: optional boolean or null`

                      Defer loading for this member. Must resolve to the same value on every enabled member of the toolset.

                    - `enabled: optional boolean or null`

                      Whether this member is offered to the model. Default is per member, per the toolset's documentation. A member whose enabled resolves false is withheld from the served schema.

                  - `left_click_drag: optional BetaBrowserLeftClickDragConfig or null`

                    `left_click_drag`'s config overrides.

                    - `defer_loading: optional boolean or null`

                      Defer loading for this member. Must resolve to the same value on every enabled member of the toolset.

                    - `enabled: optional boolean or null`

                      Whether this member is offered to the model. Default is per member, per the toolset's documentation. A member whose enabled resolves false is withheld from the served schema.

                  - `left_mouse_down: optional BetaBrowserLeftMouseDownConfig or null`

                    `left_mouse_down`'s config overrides.

                    - `defer_loading: optional boolean or null`

                      Defer loading for this member. Must resolve to the same value on every enabled member of the toolset.

                    - `enabled: optional boolean or null`

                      Whether this member is offered to the model. Default is per member, per the toolset's documentation. A member whose enabled resolves false is withheld from the served schema.

                  - `left_mouse_up: optional BetaBrowserLeftMouseUpConfig or null`

                    `left_mouse_up`'s config overrides.

                    - `defer_loading: optional boolean or null`

                      Defer loading for this member. Must resolve to the same value on every enabled member of the toolset.

                    - `enabled: optional boolean or null`

                      Whether this member is offered to the model. Default is per member, per the toolset's documentation. A member whose enabled resolves false is withheld from the served schema.

                  - `list_tabs: optional BetaBrowserListTabsConfig or null`

                    `list_tabs`'s config overrides.

                    - `defer_loading: optional boolean or null`

                      Defer loading for this member. Must resolve to the same value on every enabled member of the toolset.

                    - `enabled: optional boolean or null`

                      Whether this member is offered to the model. Default is per member, per the toolset's documentation. A member whose enabled resolves false is withheld from the served schema.

                  - `middle_click: optional BetaBrowserMiddleClickConfig or null`

                    `middle_click`'s config overrides.

                    - `defer_loading: optional boolean or null`

                      Defer loading for this member. Must resolve to the same value on every enabled member of the toolset.

                    - `enabled: optional boolean or null`

                      Whether this member is offered to the model. Default is per member, per the toolset's documentation. A member whose enabled resolves false is withheld from the served schema.

                  - `mouse_move: optional BetaBrowserMouseMoveConfig or null`

                    `mouse_move`'s config overrides.

                    - `defer_loading: optional boolean or null`

                      Defer loading for this member. Must resolve to the same value on every enabled member of the toolset.

                    - `enabled: optional boolean or null`

                      Whether this member is offered to the model. Default is per member, per the toolset's documentation. A member whose enabled resolves false is withheld from the served schema.

                  - `navigate: optional BetaBrowserNavigateConfig or null`

                    `navigate`'s config overrides.

                    - `defer_loading: optional boolean or null`

                      Defer loading for this member. Must resolve to the same value on every enabled member of the toolset.

                    - `enabled: optional boolean or null`

                      Whether this member is offered to the model. Default is per member, per the toolset's documentation. A member whose enabled resolves false is withheld from the served schema.

                  - `new_tab: optional BetaBrowserNewTabConfig or null`

                    `new_tab`'s config overrides.

                    - `defer_loading: optional boolean or null`

                      Defer loading for this member. Must resolve to the same value on every enabled member of the toolset.

                    - `enabled: optional boolean or null`

                      Whether this member is offered to the model. Default is per member, per the toolset's documentation. A member whose enabled resolves false is withheld from the served schema.

                  - `read_console: optional BetaBrowserReadConsoleConfig or null`

                    `read_console`'s config overrides.

                    - `defer_loading: optional boolean or null`

                      Defer loading for this member. Must resolve to the same value on every enabled member of the toolset.

                    - `enabled: optional boolean or null`

                      Whether this member is offered to the model. Default is per member, per the toolset's documentation. A member whose enabled resolves false is withheld from the served schema.

                  - `read_network: optional BetaBrowserReadNetworkConfig or null`

                    `read_network`'s config overrides.

                    - `defer_loading: optional boolean or null`

                      Defer loading for this member. Must resolve to the same value on every enabled member of the toolset.

                    - `enabled: optional boolean or null`

                      Whether this member is offered to the model. Default is per member, per the toolset's documentation. A member whose enabled resolves false is withheld from the served schema.

                  - `read_page: optional BetaBrowserReadPageConfig or null`

                    `read_page`'s config overrides.

                    - `defer_loading: optional boolean or null`

                      Defer loading for this member. Must resolve to the same value on every enabled member of the toolset.

                    - `enabled: optional boolean or null`

                      Whether this member is offered to the model. Default is per member, per the toolset's documentation. A member whose enabled resolves false is withheld from the served schema.

                  - `right_click: optional BetaBrowserRightClickConfig or null`

                    `right_click`'s config overrides.

                    - `defer_loading: optional boolean or null`

                      Defer loading for this member. Must resolve to the same value on every enabled member of the toolset.

                    - `enabled: optional boolean or null`

                      Whether this member is offered to the model. Default is per member, per the toolset's documentation. A member whose enabled resolves false is withheld from the served schema.

                  - `screenshot: optional BetaBrowserScreenshotConfig or null`

                    `screenshot`'s config overrides.

                    - `defer_loading: optional boolean or null`

                      Defer loading for this member. Must resolve to the same value on every enabled member of the toolset.

                    - `enabled: optional boolean or null`

                      Whether this member is offered to the model. Default is per member, per the toolset's documentation. A member whose enabled resolves false is withheld from the served schema.

                  - `scroll: optional BetaBrowserScrollConfig or null`

                    `scroll`'s config overrides.

                    - `defer_loading: optional boolean or null`

                      Defer loading for this member. Must resolve to the same value on every enabled member of the toolset.

                    - `enabled: optional boolean or null`

                      Whether this member is offered to the model. Default is per member, per the toolset's documentation. A member whose enabled resolves false is withheld from the served schema.

                  - `scroll_to: optional BetaBrowserScrollToConfig or null`

                    `scroll_to`'s config overrides.

                    - `defer_loading: optional boolean or null`

                      Defer loading for this member. Must resolve to the same value on every enabled member of the toolset.

                    - `enabled: optional boolean or null`

                      Whether this member is offered to the model. Default is per member, per the toolset's documentation. A member whose enabled resolves false is withheld from the served schema.

                  - `switch_tab: optional BetaBrowserSwitchTabConfig or null`

                    `switch_tab`'s config overrides.

                    - `defer_loading: optional boolean or null`

                      Defer loading for this member. Must resolve to the same value on every enabled member of the toolset.

                    - `enabled: optional boolean or null`

                      Whether this member is offered to the model. Default is per member, per the toolset's documentation. A member whose enabled resolves false is withheld from the served schema.

                  - `triple_click: optional BetaBrowserTripleClickConfig or null`

                    `triple_click`'s config overrides.

                    - `defer_loading: optional boolean or null`

                      Defer loading for this member. Must resolve to the same value on every enabled member of the toolset.

                    - `enabled: optional boolean or null`

                      Whether this member is offered to the model. Default is per member, per the toolset's documentation. A member whose enabled resolves false is withheld from the served schema.

                  - `wait: optional BetaBrowserWaitConfig or null`

                    `wait`'s config overrides.

                    - `defer_loading: optional boolean or null`

                      Defer loading for this member. Must resolve to the same value on every enabled member of the toolset.

                    - `enabled: optional boolean or null`

                      Whether this member is offered to the model. Default is per member, per the toolset's documentation. A member whose enabled resolves false is withheld from the served schema.

                  - `zoom: optional BetaBrowserZoomConfig or null`

                    `zoom`'s config overrides.

                    - `defer_loading: optional boolean or null`

                      Defer loading for this member. Must resolve to the same value on every enabled member of the toolset.

                    - `enabled: optional boolean or null`

                      Whether this member is offered to the model. Default is per member, per the toolset's documentation. A member whose enabled resolves false is withheld from the served schema.

              - `BetaToolComputerUse20241022 object`

                - `type: "computer_20241022"`

                - `display_height_px: number`

                  The height of the display in pixels.

                  minimum: 1

                - `display_width_px: number`

                  The width of the display in pixels.

                  minimum: 1

                - `name: "computer"`

                  Name of the tool.

                  This is how the tool will be called by the model and in `tool_use` blocks.

                - `allowed_callers: optional array of "direct" or "code_execution_20250825" or "code_execution_20260120" or "code_execution_20260521"`

                  - `"direct"`

                  - `"code_execution_20250825"`

                  - `"code_execution_20260120"`

                  - `"code_execution_20260521"`

                - `cache_control: optional BetaCacheControlEphemeral or null`

                  Create a cache control breakpoint at this content block.

                - `defer_loading: optional boolean`

                  If true, tool will not be included in initial system prompt. Only loaded when returned via tool_reference from tool search.

                - `display_number: optional number or null`

                  The X11 display number (e.g. 0, 1) for the display.

                  minimum: 0

                - `input_examples: optional array of map[unknown]`

                - `strict: optional boolean`

                  When true, guarantees schema validation on tool names and inputs

              - `BetaMemoryTool20250818 object`

                - `type: "memory_20250818"`

                - `name: "memory"`

                  Name of the tool.

                  This is how the tool will be called by the model and in `tool_use` blocks.

                - `allowed_callers: optional array of "direct" or "code_execution_20250825" or "code_execution_20260120" or "code_execution_20260521"`

                  - `"direct"`

                  - `"code_execution_20250825"`

                  - `"code_execution_20260120"`

                  - `"code_execution_20260521"`

                - `cache_control: optional BetaCacheControlEphemeral or null`

                  Create a cache control breakpoint at this content block.

                - `defer_loading: optional boolean`

                  If true, tool will not be included in initial system prompt. Only loaded when returned via tool_reference from tool search.

                - `input_examples: optional array of map[unknown]`

                - `strict: optional boolean`

                  When true, guarantees schema validation on tool names and inputs

              - `BetaToolComputerUse20250124 object`

                - `type: "computer_20250124"`

                - `display_height_px: number`

                  The height of the display in pixels.

                  minimum: 1

                - `display_width_px: number`

                  The width of the display in pixels.

                  minimum: 1

                - `name: "computer"`

                  Name of the tool.

                  This is how the tool will be called by the model and in `tool_use` blocks.

                - `allowed_callers: optional array of "direct" or "code_execution_20250825" or "code_execution_20260120" or "code_execution_20260521"`

                  - `"direct"`

                  - `"code_execution_20250825"`

                  - `"code_execution_20260120"`

                  - `"code_execution_20260521"`

                - `cache_control: optional BetaCacheControlEphemeral or null`

                  Create a cache control breakpoint at this content block.

                - `defer_loading: optional boolean`

                  If true, tool will not be included in initial system prompt. Only loaded when returned via tool_reference from tool search.

                - `display_number: optional number or null`

                  The X11 display number (e.g. 0, 1) for the display.

                  minimum: 0

                - `input_examples: optional array of map[unknown]`

                - `strict: optional boolean`

                  When true, guarantees schema validation on tool names and inputs

              - `BetaToolTextEditor20241022 object`

                - `type: "text_editor_20241022"`

                - `name: "str_replace_editor"`

                  Name of the tool.

                  This is how the tool will be called by the model and in `tool_use` blocks.

                - `allowed_callers: optional array of "direct" or "code_execution_20250825" or "code_execution_20260120" or "code_execution_20260521"`

                  - `"direct"`

                  - `"code_execution_20250825"`

                  - `"code_execution_20260120"`

                  - `"code_execution_20260521"`

                - `cache_control: optional BetaCacheControlEphemeral or null`

                  Create a cache control breakpoint at this content block.

                - `defer_loading: optional boolean`

                  If true, tool will not be included in initial system prompt. Only loaded when returned via tool_reference from tool search.

                - `input_examples: optional array of map[unknown]`

                - `strict: optional boolean`

                  When true, guarantees schema validation on tool names and inputs

              - `BetaToolComputerUse20251124 object`

                - `type: "computer_20251124"`

                - `display_height_px: number`

                  The height of the display in pixels.

                  minimum: 1

                - `display_width_px: number`

                  The width of the display in pixels.

                  minimum: 1

                - `name: "computer"`

                  Name of the tool.

                  This is how the tool will be called by the model and in `tool_use` blocks.

                - `allowed_callers: optional array of "direct" or "code_execution_20250825" or "code_execution_20260120" or "code_execution_20260521"`

                  - `"direct"`

                  - `"code_execution_20250825"`

                  - `"code_execution_20260120"`

                  - `"code_execution_20260521"`

                - `cache_control: optional BetaCacheControlEphemeral or null`

                  Create a cache control breakpoint at this content block.

                - `defer_loading: optional boolean`

                  If true, tool will not be included in initial system prompt. Only loaded when returned via tool_reference from tool search.

                - `display_number: optional number or null`

                  The X11 display number (e.g. 0, 1) for the display.

                  minimum: 0

                - `enable_zoom: optional boolean`

                  Whether to enable an action to take a zoomed-in screenshot of the screen.

                - `input_examples: optional array of map[unknown]`

                - `strict: optional boolean`

                  When true, guarantees schema validation on tool names and inputs

              - `BetaComputerToolset20260801 object`

                The computer toolset: a single `tools[]` entry (carrying no
                `name`) that declares the computer tool family. The model is
                served the family's tool with any members disabled via `configs`
                removed from its schema. Every member is enabled by default, zoom
                included. The single-tool options `display_number` and
                `enable_zoom` are not fields of a toolset entry — it carries only
                `type`, `configs`, and `cache_control`; zoom is controlled
                via `configs.zoom.enabled`.

                - `type: "computer_toolset_20260801"`

                - `cache_control: optional BetaCacheControlEphemeral or null`

                  Create a cache control breakpoint at this content block.

                - `configs: optional BetaComputerToolsetConfigs or null`

                  Sparse per-member overrides, keyed by member name. Absent, null, and {} are equivalent; a member's defaults apply wherever its key is absent.

                  - `type: optional BetaComputerTypeConfig or null`

                    `type`'s config overrides.

                    - `defer_loading: optional boolean or null`

                      Defer loading for this member. Must resolve to the same value on every enabled member of the toolset.

                    - `enabled: optional boolean or null`

                      Whether this member is offered to the model. Default is per member, per the toolset's documentation. A member whose enabled resolves false is withheld from the served schema.

                  - `cursor_position: optional BetaComputerCursorPositionConfig or null`

                    `cursor_position`'s config overrides.

                    - `defer_loading: optional boolean or null`

                      Defer loading for this member. Must resolve to the same value on every enabled member of the toolset.

                    - `enabled: optional boolean or null`

                      Whether this member is offered to the model. Default is per member, per the toolset's documentation. A member whose enabled resolves false is withheld from the served schema.

                  - `double_click: optional BetaComputerDoubleClickConfig or null`

                    `double_click`'s config overrides.

                    - `defer_loading: optional boolean or null`

                      Defer loading for this member. Must resolve to the same value on every enabled member of the toolset.

                    - `enabled: optional boolean or null`

                      Whether this member is offered to the model. Default is per member, per the toolset's documentation. A member whose enabled resolves false is withheld from the served schema.

                  - `hold_key: optional BetaComputerHoldKeyConfig or null`

                    `hold_key`'s config overrides.

                    - `defer_loading: optional boolean or null`

                      Defer loading for this member. Must resolve to the same value on every enabled member of the toolset.

                    - `enabled: optional boolean or null`

                      Whether this member is offered to the model. Default is per member, per the toolset's documentation. A member whose enabled resolves false is withheld from the served schema.

                  - `key: optional BetaComputerKeyConfig or null`

                    `key`'s config overrides.

                    - `defer_loading: optional boolean or null`

                      Defer loading for this member. Must resolve to the same value on every enabled member of the toolset.

                    - `enabled: optional boolean or null`

                      Whether this member is offered to the model. Default is per member, per the toolset's documentation. A member whose enabled resolves false is withheld from the served schema.

                  - `left_click: optional BetaComputerLeftClickConfig or null`

                    `left_click`'s config overrides.

                    - `defer_loading: optional boolean or null`

                      Defer loading for this member. Must resolve to the same value on every enabled member of the toolset.

                    - `enabled: optional boolean or null`

                      Whether this member is offered to the model. Default is per member, per the toolset's documentation. A member whose enabled resolves false is withheld from the served schema.

                  - `left_click_drag: optional BetaComputerLeftClickDragConfig or null`

                    `left_click_drag`'s config overrides.

                    - `defer_loading: optional boolean or null`

                      Defer loading for this member. Must resolve to the same value on every enabled member of the toolset.

                    - `enabled: optional boolean or null`

                      Whether this member is offered to the model. Default is per member, per the toolset's documentation. A member whose enabled resolves false is withheld from the served schema.

                  - `left_mouse_down: optional BetaComputerLeftMouseDownConfig or null`

                    `left_mouse_down`'s config overrides.

                    - `defer_loading: optional boolean or null`

                      Defer loading for this member. Must resolve to the same value on every enabled member of the toolset.

                    - `enabled: optional boolean or null`

                      Whether this member is offered to the model. Default is per member, per the toolset's documentation. A member whose enabled resolves false is withheld from the served schema.

                  - `left_mouse_up: optional BetaComputerLeftMouseUpConfig or null`

                    `left_mouse_up`'s config overrides.

                    - `defer_loading: optional boolean or null`

                      Defer loading for this member. Must resolve to the same value on every enabled member of the toolset.

                    - `enabled: optional boolean or null`

                      Whether this member is offered to the model. Default is per member, per the toolset's documentation. A member whose enabled resolves false is withheld from the served schema.

                  - `middle_click: optional BetaComputerMiddleClickConfig or null`

                    `middle_click`'s config overrides.

                    - `defer_loading: optional boolean or null`

                      Defer loading for this member. Must resolve to the same value on every enabled member of the toolset.

                    - `enabled: optional boolean or null`

                      Whether this member is offered to the model. Default is per member, per the toolset's documentation. A member whose enabled resolves false is withheld from the served schema.

                  - `mouse_move: optional BetaComputerMouseMoveConfig or null`

                    `mouse_move`'s config overrides.

                    - `defer_loading: optional boolean or null`

                      Defer loading for this member. Must resolve to the same value on every enabled member of the toolset.

                    - `enabled: optional boolean or null`

                      Whether this member is offered to the model. Default is per member, per the toolset's documentation. A member whose enabled resolves false is withheld from the served schema.

                  - `right_click: optional BetaComputerRightClickConfig or null`

                    `right_click`'s config overrides.

                    - `defer_loading: optional boolean or null`

                      Defer loading for this member. Must resolve to the same value on every enabled member of the toolset.

                    - `enabled: optional boolean or null`

                      Whether this member is offered to the model. Default is per member, per the toolset's documentation. A member whose enabled resolves false is withheld from the served schema.

                  - `screenshot: optional BetaComputerScreenshotConfig or null`

                    `screenshot`'s config overrides.

                    - `defer_loading: optional boolean or null`

                      Defer loading for this member. Must resolve to the same value on every enabled member of the toolset.

                    - `enabled: optional boolean or null`

                      Whether this member is offered to the model. Default is per member, per the toolset's documentation. A member whose enabled resolves false is withheld from the served schema.

                  - `scroll: optional BetaComputerScrollConfig or null`

                    `scroll`'s config overrides.

                    - `defer_loading: optional boolean or null`

                      Defer loading for this member. Must resolve to the same value on every enabled member of the toolset.

                    - `enabled: optional boolean or null`

                      Whether this member is offered to the model. Default is per member, per the toolset's documentation. A member whose enabled resolves false is withheld from the served schema.

                  - `triple_click: optional BetaComputerTripleClickConfig or null`

                    `triple_click`'s config overrides.

                    - `defer_loading: optional boolean or null`

                      Defer loading for this member. Must resolve to the same value on every enabled member of the toolset.

                    - `enabled: optional boolean or null`

                      Whether this member is offered to the model. Default is per member, per the toolset's documentation. A member whose enabled resolves false is withheld from the served schema.

                  - `wait: optional BetaComputerWaitConfig or null`

                    `wait`'s config overrides.

                    - `defer_loading: optional boolean or null`

                      Defer loading for this member. Must resolve to the same value on every enabled member of the toolset.

                    - `enabled: optional boolean or null`

                      Whether this member is offered to the model. Default is per member, per the toolset's documentation. A member whose enabled resolves false is withheld from the served schema.

                  - `zoom: optional BetaComputerZoomConfig or null`

                    `zoom`'s config overrides.

                    - `defer_loading: optional boolean or null`

                      Defer loading for this member. Must resolve to the same value on every enabled member of the toolset.

                    - `enabled: optional boolean or null`

                      Whether this member is offered to the model. Default is per member, per the toolset's documentation. A member whose enabled resolves false is withheld from the served schema.

              - `BetaToolTextEditor20250124 object`

                - `type: "text_editor_20250124"`

                - `name: "str_replace_editor"`

                  Name of the tool.

                  This is how the tool will be called by the model and in `tool_use` blocks.

                - `allowed_callers: optional array of "direct" or "code_execution_20250825" or "code_execution_20260120" or "code_execution_20260521"`

                  - `"direct"`

                  - `"code_execution_20250825"`

                  - `"code_execution_20260120"`

                  - `"code_execution_20260521"`

                - `cache_control: optional BetaCacheControlEphemeral or null`

                  Create a cache control breakpoint at this content block.

                - `defer_loading: optional boolean`

                  If true, tool will not be included in initial system prompt. Only loaded when returned via tool_reference from tool search.

                - `input_examples: optional array of map[unknown]`

                - `strict: optional boolean`

                  When true, guarantees schema validation on tool names and inputs

              - `BetaToolTextEditor20250429 object`

                - `type: "text_editor_20250429"`

                - `name: "str_replace_based_edit_tool"`

                  Name of the tool.

                  This is how the tool will be called by the model and in `tool_use` blocks.

                - `allowed_callers: optional array of "direct" or "code_execution_20250825" or "code_execution_20260120" or "code_execution_20260521"`

                  - `"direct"`

                  - `"code_execution_20250825"`

                  - `"code_execution_20260120"`

                  - `"code_execution_20260521"`

                - `cache_control: optional BetaCacheControlEphemeral or null`

                  Create a cache control breakpoint at this content block.

                - `defer_loading: optional boolean`

                  If true, tool will not be included in initial system prompt. Only loaded when returned via tool_reference from tool search.

                - `input_examples: optional array of map[unknown]`

                - `strict: optional boolean`

                  When true, guarantees schema validation on tool names and inputs

              - `BetaToolTextEditor20250728 object`

                - `type: "text_editor_20250728"`

                - `name: "str_replace_based_edit_tool"`

                  Name of the tool.

                  This is how the tool will be called by the model and in `tool_use` blocks.

                - `allowed_callers: optional array of "direct" or "code_execution_20250825" or "code_execution_20260120" or "code_execution_20260521"`

                  - `"direct"`

                  - `"code_execution_20250825"`

                  - `"code_execution_20260120"`

                  - `"code_execution_20260521"`

                - `cache_control: optional BetaCacheControlEphemeral or null`

                  Create a cache control breakpoint at this content block.

                - `defer_loading: optional boolean`

                  If true, tool will not be included in initial system prompt. Only loaded when returned via tool_reference from tool search.

                - `input_examples: optional array of map[unknown]`

                - `max_characters: optional number or null`

                  Maximum number of characters to display when viewing a file. If not specified, defaults to displaying the full file.

                  minimum: 1

                - `strict: optional boolean`

                  When true, guarantees schema validation on tool names and inputs

              - `BetaWebSearchTool20250305 object`

                - `type: "web_search_20250305"`

                - `name: "web_search"`

                  Name of the tool.

                  This is how the tool will be called by the model and in `tool_use` blocks.

                - `allowed_callers: optional array of "direct" or "code_execution_20250825" or "code_execution_20260120" or "code_execution_20260521"`

                  - `"direct"`

                  - `"code_execution_20250825"`

                  - `"code_execution_20260120"`

                  - `"code_execution_20260521"`

                - `allowed_domains: optional array of string or null`

                  If provided, only these domains will be included in results. Cannot be used alongside `blocked_domains`.

                - `blocked_domains: optional array of string or null`

                  If provided, these domains will never appear in results. Cannot be used alongside `allowed_domains`.

                - `cache_control: optional BetaCacheControlEphemeral or null`

                  Create a cache control breakpoint at this content block.

                - `defer_loading: optional boolean`

                  If true, tool will not be included in initial system prompt. Only loaded when returned via tool_reference from tool search.

                - `max_uses: optional number or null`

                  Maximum number of times the tool can be used in the API request.

                  minimum: 1

                - `strict: optional boolean`

                  When true, guarantees schema validation on tool names and inputs

                - `user_location: optional BetaUserLocation or null`

                  Parameters for the user's location. Used to provide more relevant search results.

                  - `type: "approximate"`

                  - `city: optional string or null`

                    The city of the user.

                    minLength: 1, maxLength: 255

                  - `country: optional string or null`

                    The two letter [ISO country code](https://en.wikipedia.org/wiki/ISO_3166-1_alpha-2) of the user.

                    minLength: 2, maxLength: 2

                  - `region: optional string or null`

                    The region of the user.

                    minLength: 1, maxLength: 255

                  - `timezone: optional string or null`

                    The [IANA timezone](https://nodatime.org/TimeZones) of the user.

                    minLength: 1, maxLength: 255

              - `BetaWebFetchTool20250910 object`

                - `type: "web_fetch_20250910"`

                - `name: "web_fetch"`

                  Name of the tool.

                  This is how the tool will be called by the model and in `tool_use` blocks.

                - `allowed_callers: optional array of "direct" or "code_execution_20250825" or "code_execution_20260120" or "code_execution_20260521"`

                  - `"direct"`

                  - `"code_execution_20250825"`

                  - `"code_execution_20260120"`

                  - `"code_execution_20260521"`

                - `allowed_domains: optional array of string or null`

                  List of domains to allow fetching from

                - `blocked_domains: optional array of string or null`

                  List of domains to block fetching from

                - `cache_control: optional BetaCacheControlEphemeral or null`

                  Create a cache control breakpoint at this content block.

                - `citations: optional BetaCitationsConfigParam or null`

                  Citations configuration for fetched documents. Citations are disabled by default.

                  - `enabled: optional boolean`

                - `defer_loading: optional boolean`

                  If true, tool will not be included in initial system prompt. Only loaded when returned via tool_reference from tool search.

                - `max_content_tokens: optional number or null`

                  Maximum number of tokens used by including web page text content in the context. The limit is approximate and does not apply to binary content such as PDFs.

                  minimum: 1

                - `max_uses: optional number or null`

                  Maximum number of times the tool can be used in the API request.

                  minimum: 1

                - `strict: optional boolean`

                  When true, guarantees schema validation on tool names and inputs

                - `url_sources: optional BetaWebFetchURLSources or null`

                  Which sources contribute to the set of URLs the tool may fetch. Omitted means every source.

                  - `client_tool_results: optional BetaWebFetchURLSourceAll or BetaWebFetchURLSourceNone or BetaWebFetchURLSourceOnly or BetaWebFetchURLSourceExcept`

                    Which client tools' results contribute fetchable URLs: "all", "none", or an only or except list of client tool names from tools[].

                    - `BetaWebFetchURLSourceAll object`

                      The `url_sources` variant under which a source contributes in
                      full: every result of the tool filter's source, or all user input.

                      - `type: "all"`

                    - `BetaWebFetchURLSourceNone object`

                      The `url_sources` variant under which a source contributes nothing:
                      no result of the tool filter's source, or no user input.

                      - `type: "none"`

                    - `BetaWebFetchURLSourceOnly object`

                      The tool filter variant under which only the named tools' results
                      contribute.

                      - `type: "only"`

                      - `tools: array of BetaWebFetchURLSourceToolReference`

                        - `type: "tool_reference"`

                        - `name: string`

                    - `BetaWebFetchURLSourceExcept object`

                      The tool filter variant under which every result but the named
                      tools' contributes.

                      - `type: "except"`

                      - `tools: array of BetaWebFetchURLSourceToolReference`

                        - `type: "tool_reference"`

                        - `name: string`

                  - `server_tool_results: optional BetaWebFetchURLSourceAll or BetaWebFetchURLSourceNone or BetaWebFetchURLSourceOnly or BetaWebFetchURLSourceExcept`

                    Which server tools' results contribute fetchable URLs: "all", "none", or an only or except list of server tool names from tools[]; only web_search and web_fetch results ever contribute.

                    - `BetaWebFetchURLSourceAll object`

                      The `url_sources` variant under which a source contributes in
                      full: every result of the tool filter's source, or all user input.

                    - `BetaWebFetchURLSourceNone object`

                      The `url_sources` variant under which a source contributes nothing:
                      no result of the tool filter's source, or no user input.

                    - `BetaWebFetchURLSourceOnly object`

                      The tool filter variant under which only the named tools' results
                      contribute.

                    - `BetaWebFetchURLSourceExcept object`

                      The tool filter variant under which every result but the named
                      tools' contributes.

                  - `user_input: optional BetaWebFetchURLSourceAll or BetaWebFetchURLSourceNone`

                    Whether URLs in user messages are fetchable: "all" or "none".

                    - `BetaWebFetchURLSourceAll object`

                      The `url_sources` variant under which a source contributes in
                      full: every result of the tool filter's source, or all user input.

                    - `BetaWebFetchURLSourceNone object`

                      The `url_sources` variant under which a source contributes nothing:
                      no result of the tool filter's source, or no user input.

              - `BetaWebSearchTool20260209 object`

                - `type: "web_search_20260209"`

                - `name: "web_search"`

                  Name of the tool.

                  This is how the tool will be called by the model and in `tool_use` blocks.

                - `allowed_callers: optional array of "direct" or "code_execution_20250825" or "code_execution_20260120" or "code_execution_20260521"`

                  - `"direct"`

                  - `"code_execution_20250825"`

                  - `"code_execution_20260120"`

                  - `"code_execution_20260521"`

                - `allowed_domains: optional array of string or null`

                  If provided, only these domains will be included in results. Cannot be used alongside `blocked_domains`.

                - `blocked_domains: optional array of string or null`

                  If provided, these domains will never appear in results. Cannot be used alongside `allowed_domains`.

                - `cache_control: optional BetaCacheControlEphemeral or null`

                  Create a cache control breakpoint at this content block.

                - `defer_loading: optional boolean`

                  If true, tool will not be included in initial system prompt. Only loaded when returned via tool_reference from tool search.

                - `max_uses: optional number or null`

                  Maximum number of times the tool can be used in the API request.

                  minimum: 1

                - `strict: optional boolean`

                  When true, guarantees schema validation on tool names and inputs

                - `user_location: optional BetaUserLocation or null`

                  Parameters for the user's location. Used to provide more relevant search results.

              - `BetaWebFetchTool20260209 object`

                - `type: "web_fetch_20260209"`

                - `name: "web_fetch"`

                  Name of the tool.

                  This is how the tool will be called by the model and in `tool_use` blocks.

                - `allowed_callers: optional array of "direct" or "code_execution_20250825" or "code_execution_20260120" or "code_execution_20260521"`

                  - `"direct"`

                  - `"code_execution_20250825"`

                  - `"code_execution_20260120"`

                  - `"code_execution_20260521"`

                - `allowed_domains: optional array of string or null`

                  List of domains to allow fetching from

                - `blocked_domains: optional array of string or null`

                  List of domains to block fetching from

                - `cache_control: optional BetaCacheControlEphemeral or null`

                  Create a cache control breakpoint at this content block.

                - `citations: optional BetaCitationsConfigParam or null`

                  Citations configuration for fetched documents. Citations are disabled by default.

                - `defer_loading: optional boolean`

                  If true, tool will not be included in initial system prompt. Only loaded when returned via tool_reference from tool search.

                - `max_content_tokens: optional number or null`

                  Maximum number of tokens used by including web page text content in the context. The limit is approximate and does not apply to binary content such as PDFs.

                  minimum: 1

                - `max_uses: optional number or null`

                  Maximum number of times the tool can be used in the API request.

                  minimum: 1

                - `strict: optional boolean`

                  When true, guarantees schema validation on tool names and inputs

                - `url_sources: optional BetaWebFetchURLSources or null`

                  Which sources contribute to the set of URLs the tool may fetch. Omitted means every source.

              - `BetaWebFetchTool20260309 object`

                Web fetch tool with use_cache parameter for bypassing cached content.

                - `type: "web_fetch_20260309"`

                - `name: "web_fetch"`

                  Name of the tool.

                  This is how the tool will be called by the model and in `tool_use` blocks.

                - `allowed_callers: optional array of "direct" or "code_execution_20250825" or "code_execution_20260120" or "code_execution_20260521"`

                  - `"direct"`

                  - `"code_execution_20250825"`

                  - `"code_execution_20260120"`

                  - `"code_execution_20260521"`

                - `allowed_domains: optional array of string or null`

                  List of domains to allow fetching from

                - `blocked_domains: optional array of string or null`

                  List of domains to block fetching from

                - `cache_control: optional BetaCacheControlEphemeral or null`

                  Create a cache control breakpoint at this content block.

                - `citations: optional BetaCitationsConfigParam or null`

                  Citations configuration for fetched documents. Citations are disabled by default.

                - `defer_loading: optional boolean`

                  If true, tool will not be included in initial system prompt. Only loaded when returned via tool_reference from tool search.

                - `max_content_tokens: optional number or null`

                  Maximum number of tokens used by including web page text content in the context. The limit is approximate and does not apply to binary content such as PDFs.

                  minimum: 1

                - `max_uses: optional number or null`

                  Maximum number of times the tool can be used in the API request.

                  minimum: 1

                - `strict: optional boolean`

                  When true, guarantees schema validation on tool names and inputs

                - `url_sources: optional BetaWebFetchURLSources or null`

                  Which sources contribute to the set of URLs the tool may fetch. Omitted means every source.

                - `use_cache: optional boolean`

                  Whether to use cached content. Set to false to bypass the cache and fetch fresh content. Only set to false when the user explicitly requests fresh content or when fetching rapidly-changing sources.

              - `BetaWebSearchTool20260318 object`

                - `type: "web_search_20260318"`

                - `name: "web_search"`

                  Name of the tool.

                  This is how the tool will be called by the model and in `tool_use` blocks.

                - `allowed_callers: optional array of "direct" or "code_execution_20250825" or "code_execution_20260120" or "code_execution_20260521"`

                  - `"direct"`

                  - `"code_execution_20250825"`

                  - `"code_execution_20260120"`

                  - `"code_execution_20260521"`

                - `allowed_domains: optional array of string or null`

                  If provided, only these domains will be included in results. Cannot be used alongside `blocked_domains`.

                - `blocked_domains: optional array of string or null`

                  If provided, these domains will never appear in results. Cannot be used alongside `allowed_domains`.

                - `cache_control: optional BetaCacheControlEphemeral or null`

                  Create a cache control breakpoint at this content block.

                - `defer_loading: optional boolean`

                  If true, tool will not be included in initial system prompt. Only loaded when returned via tool_reference from tool search.

                - `max_uses: optional number or null`

                  Maximum number of times the tool can be used in the API request.

                  minimum: 1

                - `response_inclusion: optional "full" or "excluded"`

                  How this tool's result blocks appear in the API response when the result was consumed by a completed code_execution call in the same turn. 'full' returns the complete content (default). 'excluded' drops the nested server_tool_use and result block pair entirely. Results from direct calls, or from code_execution calls that paused before completing, are always returned in full so they can be sent back on the next turn.

                  - `"full"`

                  - `"excluded"`

                - `strict: optional boolean`

                  When true, guarantees schema validation on tool names and inputs

                - `user_location: optional BetaUserLocation or null`

                  Parameters for the user's location. Used to provide more relevant search results.

              - `BetaWebFetchTool20260318 object`

                - `type: "web_fetch_20260318"`

                - `name: "web_fetch"`

                  Name of the tool.

                  This is how the tool will be called by the model and in `tool_use` blocks.

                - `allowed_callers: optional array of "direct" or "code_execution_20250825" or "code_execution_20260120" or "code_execution_20260521"`

                  - `"direct"`

                  - `"code_execution_20250825"`

                  - `"code_execution_20260120"`

                  - `"code_execution_20260521"`

                - `allowed_domains: optional array of string or null`

                  List of domains to allow fetching from

                - `blocked_domains: optional array of string or null`

                  List of domains to block fetching from

                - `cache_control: optional BetaCacheControlEphemeral or null`

                  Create a cache control breakpoint at this content block.

                - `citations: optional BetaCitationsConfigParam or null`

                  Citations configuration for fetched documents. Citations are disabled by default.

                - `defer_loading: optional boolean`

                  If true, tool will not be included in initial system prompt. Only loaded when returned via tool_reference from tool search.

                - `max_content_tokens: optional number or null`

                  Maximum number of tokens used by including web page text content in the context. The limit is approximate and does not apply to binary content such as PDFs.

                  minimum: 1

                - `max_uses: optional number or null`

                  Maximum number of times the tool can be used in the API request.

                  minimum: 1

                - `response_inclusion: optional "full" or "excluded"`

                  How this tool's result blocks appear in the API response when the result was consumed by a completed code_execution call in the same turn. 'full' returns the complete content (default). 'excluded' drops the nested server_tool_use and result block pair entirely. Results from direct calls, or from code_execution calls that paused before completing, are always returned in full so they can be sent back on the next turn.

                  - `"full"`

                  - `"excluded"`

                - `strict: optional boolean`

                  When true, guarantees schema validation on tool names and inputs

                - `url_sources: optional BetaWebFetchURLSources or null`

                  Which sources contribute to the set of URLs the tool may fetch. Omitted means every source.

                - `use_cache: optional boolean`

                  Whether to use cached content. Set to false to bypass the cache and fetch fresh content. Only set to false when the user explicitly requests fresh content or when fetching rapidly-changing sources.

              - `BetaAdvisorTool20260301 object`

                - `type: "advisor_20260301"`

                - `model: Model`

                  The model that will complete your prompt.

                  See [models](https://docs.anthropic.com/en/docs/models-overview) for additional details and options.

                  - `"claude-opus-5-6"`

                    Powerful intelligence for coding, knowledge work, and long-running agents

                  - `"claude-sonnet-5-6"`

                    Efficient model for coding and agents

                  - `"claude-fable-5-2"`

                    Built for the most ambitious work in coding, enterprise workflows, and the sciences

                  - `"claude-mythos-5-2"`

                    Built for the most demanding cybersecurity and life sciences research, available through verification programs

                  - `"claude-haiku-5-5"`

                    Fastest model for high-volume, real-time tasks

                  - `"claude-sonnet-5-5"`

                    Efficient model for coding and agents

                  - `"claude-fable-5-1"`

                    Frontier intelligence for ambitious tasks across coding, scientific discovery, and enterprise workflows

                  - `"claude-opus-5-5"`

                    Powerful intelligence for coding, knowledge work, and long-running agents

                  - `"claude-mythos-5-1"`

                    Our most capable model for cybersecurity and biology research, available through trusted access programs

                  - `"claude-sonnet-5"`

                    Efficient model for coding and agents

                  - `"claude-fable-5"`

                    Next generation of intelligence for the hardest knowledge work and coding problems

                  - `"claude-mythos-5"`

                    Most capable model for cybersecurity and biology research

                  - `"claude-opus-5"`

                    Powerful intelligence for long-running agents and coding

                  - `"claude-opus-4-8"`

                    Powerful intelligence for long-running agents and coding

                  - `"claude-opus-4-7"`

                    Powerful intelligence for long-running agents and coding

                  - `"claude-opus-4-6"`

                    Powerful intelligence for long-running agents and coding

                  - `"claude-sonnet-4-6"`

                    Best combination of speed and intelligence

                  - `"claude-haiku-4-5"`

                  - `"claude-haiku-4-5-20251001"`

                  - `"claude-opus-4-5"`

                    **Deprecated**: Will reach end-of-life on January 22, 2027. Please migrate to claude-opus-5-5. Visit https://docs.anthropic.com/en/docs/resources/model-deprecations for more information.

                    Powerful intelligence for long-running agents and coding

                  - `"claude-opus-4-5-20251101"`

                    **Deprecated**: Will reach end-of-life on January 22, 2027. Please migrate to claude-opus-5-5. Visit https://docs.anthropic.com/en/docs/resources/model-deprecations for more information.

                    Powerful intelligence for long-running agents and coding

                  - `string`

                - `name: "advisor"`

                  Name of the tool.

                  This is how the tool will be called by the model and in `tool_use` blocks.

                - `allowed_callers: optional array of "direct" or "code_execution_20250825" or "code_execution_20260120" or "code_execution_20260521"`

                  - `"direct"`

                  - `"code_execution_20250825"`

                  - `"code_execution_20260120"`

                  - `"code_execution_20260521"`

                - `cache_control: optional BetaCacheControlEphemeral or null`

                  Create a cache control breakpoint at this content block.

                - `caching: optional BetaCacheControlEphemeral or null`

                  Caching for the advisor's own prompt. When set, each advisor call writes a cache entry at the given TTL so subsequent calls in the same conversation read the stable prefix. When omitted, the advisor prompt is not cached.

                - `defer_loading: optional boolean`

                  If true, tool will not be included in initial system prompt. Only loaded when returned via tool_reference from tool search.

                - `max_tokens: optional number or null`

                  Bounds the advisor's total output (thinking + text) per call. When the advisor hits this cap, the returned advisor_result or advisor_redacted_result block carries stop_reason='max_tokens', and a truncation note is appended to the advice text the worker model sees (inside the encrypted blob in redacted mode). When set, the API also passes the advisor its remaining-token budget, so the advisor shapes its output toward the cap. When omitted, the advisor model's default output cap applies and the API doesn't pass a budget.

                  minimum: 1024

                - `max_uses: optional number or null`

                  Maximum number of times the tool can be used in the API request.

                  minimum: 1

                - `strict: optional boolean`

                  When true, guarantees schema validation on tool names and inputs

              - `BetaToolSearchToolBM25_20251119 object`

                - `type: "tool_search_tool_bm25_20251119" or "tool_search_tool_bm25"`

                  - `"tool_search_tool_bm25_20251119"`

                  - `"tool_search_tool_bm25"`

                - `name: "tool_search_tool_bm25"`

                  Name of the tool.

                  This is how the tool will be called by the model and in `tool_use` blocks.

                - `allowed_callers: optional array of "direct" or "code_execution_20250825" or "code_execution_20260120" or "code_execution_20260521"`

                  - `"direct"`

                  - `"code_execution_20250825"`

                  - `"code_execution_20260120"`

                  - `"code_execution_20260521"`

                - `cache_control: optional BetaCacheControlEphemeral or null`

                  Create a cache control breakpoint at this content block.

                - `defer_loading: optional boolean`

                  If true, tool will not be included in initial system prompt. Only loaded when returned via tool_reference from tool search.

                - `strict: optional boolean`

                  When true, guarantees schema validation on tool names and inputs

              - `BetaToolSearchToolRegex20251119 object`

                - `type: "tool_search_tool_regex_20251119" or "tool_search_tool_regex"`

                  - `"tool_search_tool_regex_20251119"`

                  - `"tool_search_tool_regex"`

                - `name: "tool_search_tool_regex"`

                  Name of the tool.

                  This is how the tool will be called by the model and in `tool_use` blocks.

                - `allowed_callers: optional array of "direct" or "code_execution_20250825" or "code_execution_20260120" or "code_execution_20260521"`

                  - `"direct"`

                  - `"code_execution_20250825"`

                  - `"code_execution_20260120"`

                  - `"code_execution_20260521"`

                - `cache_control: optional BetaCacheControlEphemeral or null`

                  Create a cache control breakpoint at this content block.

                - `defer_loading: optional boolean`

                  If true, tool will not be included in initial system prompt. Only loaded when returned via tool_reference from tool search.

                - `strict: optional boolean`

                  When true, guarantees schema validation on tool names and inputs

              - `BetaMCPToolset object`

                Configuration for a group of tools from an MCP server.

                Allows configuring enabled status and defer_loading for all tools
                from an MCP server, with optional per-tool overrides.

                - `type: "mcp_toolset"`

                - `mcp_server_name: string`

                  Name of the MCP server to configure tools for

                  minLength: 1, maxLength: 255

                - `cache_control: optional BetaCacheControlEphemeral or null`

                  Create a cache control breakpoint at this content block.

                - `configs: optional map[BetaMCPToolConfig] or null`

                  Configuration overrides for specific tools, keyed by tool name

                  - `defer_loading: optional boolean`

                  - `enabled: optional boolean`

                - `default_config: optional BetaMCPToolDefaultConfig`

                  Default configuration applied to all tools from this server

                  - `defer_loading: optional boolean`

                  - `enabled: optional boolean`

                - `tools: optional array of BetaMCPToolParam or null`

                  The server's tool listing, pinned: when present, the server is not asked for its tools before sampling and exactly these entries, with `default_config` and `configs` applied, are the toolset's tools. Copy it from the `mcp_tool_listing` block of an earlier response.

                  - `input_schema: map[unknown]`

                    The tool's input schema as the MCP server lists it, verbatim.

                  - `name: string`

                    The tool's name as the MCP server lists it (not prefixed with the server name).

                    minLength: 1

                  - `description: optional string or null`

                    The tool's description as the MCP server lists it.

              - `BetaWaitTool20261101 object`

                The tool that the model calls when it has nothing to do until a running
                tool call has a result.

                Declare it from the first request of a conversation, so that `tools` does not
                change midway. A request must declare it once `messages` holds a `tool_result`
                whose `status` is `running`, or a later result for the same call.

                The API does not wait. After a `wait` call, send your next request when a
                result is ready, or when any `timeout_seconds` in the `wait` call's input or
                your `max_wait_seconds` has passed. In that request, answer the `wait` call
                with a `tool_result` of its own, and send each ready result as a `tool_result`
                with the `tool_use_id` of the call that it belongs to.

                - `type: "wait_20261101"`

                - `name: "wait"`

                  Name of the tool.

                  This is how the tool will be called by the model and in `tool_use` blocks.

                - `cache_control: optional BetaCacheControlEphemeral or null`

                  Create a cache control breakpoint at this content block.

                - `max_wait_seconds: optional number`

                  The longest that one wait may last, in seconds. The model is told this limit. The API does not enforce it, so your code must end the wait.

                  minimum: 1, maximum: 86400

        - `cache_control: optional BetaCacheControlEphemeral or null`

          Create a cache control breakpoint at this content block.

      - `BetaRequestToolRemovalBlock object`

        Mid-conversation directive to withdraw a tool.

        `tool` references a tool (or MCP toolset) by name: one declared in the
        request's `tools` or defined earlier in `messages`. It is no longer
        offered to the model from this point in the conversation onward.

        - `type: "tool_removal"`

        - `tool: BetaToolChangeToolReference or BetaToolChangeMCPToolReference or BetaToolChangeMCPToolsetReference`

          - `BetaToolChangeToolReference object`

            Reference to a single tool, by the name the model uses to call it: a
            tool declared in `tools` or defined by an earlier `tool_addition`
            block. Does not accept the composed `{server}_{name}` form the server
            assigns to MCP-resolved tools; use `mcp_tool_reference` or
            `mcp_toolset_reference` for those.

          - `BetaToolChangeMCPToolReference object`

            Reference to a single MCP tool by its server and remote name; the
            same `server_name`/`name` pair `mcp_tool_use` carries.

          - `BetaToolChangeMCPToolsetReference object`

            Reference to every tool in the named MCP server's toolset.

        - `cache_control: optional BetaCacheControlEphemeral or null`

          Create a cache control breakpoint at this content block.

  - `output_config: optional BetaSystemMessageOutputConfig or null`

    Per-message output configuration on a role:"system" input message.

    Fields here apply per-turn; `format` remains top-level only. An
    empty `{}` is accepted on a message that carries content; a message
    with neither content nor output_config fields is rejected.

    - `effort: optional "low" or "medium" or "high" or 2 more or null`

      How much effort the model should put into its response. Higher effort levels may result in more thorough analysis but take longer.

      Valid values are `low`, `medium`, `high`, `xhigh`, or `max`.

      - `"low"`

      - `"medium"`

      - `"high"`

      - `"xhigh"`

      - `"max"`

### Beta Text Block

- `BetaTextBlock object`

  - `type: "text"`

    default: text

  - `citations: array of BetaTextCitation or null`

    Citations supporting the text block.

    The type of citation returned will depend on the type of document being cited. Citing a PDF results in `page_location`, plain text results in `char_location`, and content document results in `content_block_location`.

    - `BetaCitationCharLocation object`

      - `type: "char_location"`

        default: char_location

      - `cited_text: string`

      - `document_index: number`

        minimum: 0

      - `document_title: string or null`

      - `end_char_index: number`

      - `file_id: string or null`

      - `start_char_index: number`

        minimum: 0

    - `BetaCitationPageLocation object`

      - `type: "page_location"`

        default: page_location

      - `cited_text: string`

      - `document_index: number`

        minimum: 0

      - `document_title: string or null`

      - `end_page_number: number`

      - `file_id: string or null`

      - `start_page_number: number`

        minimum: 1

    - `BetaCitationContentBlockLocation object`

      - `type: "content_block_location"`

        default: content_block_location

      - `cited_text: string`

        The full text of the cited block range, concatenated.

        Always equals the contents of `content[start_block_index:end_block_index]` joined together. The text block is the minimal citable unit; this field is never a substring of a single block. Not counted toward output tokens, and not counted toward input tokens when sent back in subsequent turns.

      - `document_index: number`

        minimum: 0

      - `document_title: string or null`

      - `end_block_index: number`

        Exclusive 0-based end index of the cited block range in the source's `content` array.

        Always greater than `start_block_index`; a single-block citation has `end_block_index = start_block_index + 1`.

      - `file_id: string or null`

      - `start_block_index: number`

        0-based index of the first cited block in the source's `content` array.

        minimum: 0

    - `BetaCitationsWebSearchResultLocation object`

      - `type: "web_search_result_location"`

        default: web_search_result_location

      - `cited_text: string`

      - `encrypted_index: string`

      - `title: string or null`

        maxLength: 512

      - `url: string`

    - `BetaCitationSearchResultLocation object`

      - `type: "search_result_location"`

        default: search_result_location

      - `cited_text: string`

        The full text of the cited block range, concatenated.

        Always equals the contents of `content[start_block_index:end_block_index]` joined together. The text block is the minimal citable unit; this field is never a substring of a single block. Not counted toward output tokens, and not counted toward input tokens when sent back in subsequent turns.

      - `end_block_index: number`

        Exclusive 0-based end index of the cited block range in the source's `content` array.

        Always greater than `start_block_index`; a single-block citation has `end_block_index = start_block_index + 1`.

      - `search_result_index: number`

        0-based index of the cited search result among all `search_result` content blocks in the request, in the order they appear across messages and tool results.

        Counted separately from `document_index`; server-side web search results are not included in this count.

        minimum: 0

      - `source: string`

      - `start_block_index: number`

        0-based index of the first cited block in the source's `content` array.

        minimum: 0

      - `title: string or null`

  - `text: string`

### Beta Text Block Param

- `BetaTextBlockParam object`

  - `type: "text"`

  - `text: string`

    minLength: 1

  - `cache_control: optional BetaCacheControlEphemeral or null`

    Create a cache control breakpoint at this content block.

    - `type: "ephemeral"`

    - `ttl: optional "5m" or "1h"`

      The time-to-live for the cache control breakpoint.

      This may be one the following values:

      - `5m`: 5 minutes
      - `1h`: 1 hour

      Defaults to `5m`. See [prompt caching pricing](https://platform.claude.com/docs/en/build-with-claude/prompt-caching?sdk=http) for details.

      - `"5m"`

      - `"1h"`

  - `citations: optional array of BetaTextCitationParam or null`

    - `BetaCitationCharLocationParam object`

      - `type: "char_location"`

      - `cited_text: string`

      - `document_index: number`

        minimum: 0

      - `document_title: string or null`

        minLength: 1, maxLength: 500

      - `end_char_index: number`

      - `start_char_index: number`

        minimum: 0

    - `BetaCitationPageLocationParam object`

      - `type: "page_location"`

      - `cited_text: string`

      - `document_index: number`

        minimum: 0

      - `document_title: string or null`

        minLength: 1, maxLength: 500

      - `end_page_number: number`

      - `start_page_number: number`

        minimum: 1

    - `BetaCitationContentBlockLocationParam object`

      - `type: "content_block_location"`

      - `cited_text: string`

        The full text of the cited block range, concatenated.

        Always equals the contents of `content[start_block_index:end_block_index]` joined together. The text block is the minimal citable unit; this field is never a substring of a single block. Not counted toward output tokens, and not counted toward input tokens when sent back in subsequent turns.

      - `document_index: number`

        minimum: 0

      - `document_title: string or null`

        minLength: 1, maxLength: 500

      - `end_block_index: number`

        Exclusive 0-based end index of the cited block range in the source's `content` array.

        Always greater than `start_block_index`; a single-block citation has `end_block_index = start_block_index + 1`.

      - `start_block_index: number`

        0-based index of the first cited block in the source's `content` array.

        minimum: 0

    - `BetaCitationWebSearchResultLocationParam object`

      - `type: "web_search_result_location"`

      - `cited_text: string`

      - `encrypted_index: string`

      - `title: string or null`

        minLength: 1, maxLength: 512

      - `url: string`

        minLength: 1

    - `BetaCitationSearchResultLocationParam object`

      - `type: "search_result_location"`

      - `cited_text: string`

        The full text of the cited block range, concatenated.

        Always equals the contents of `content[start_block_index:end_block_index]` joined together. The text block is the minimal citable unit; this field is never a substring of a single block. Not counted toward output tokens, and not counted toward input tokens when sent back in subsequent turns.

      - `end_block_index: number`

        Exclusive 0-based end index of the cited block range in the source's `content` array.

        Always greater than `start_block_index`; a single-block citation has `end_block_index = start_block_index + 1`.

      - `search_result_index: number`

        0-based index of the cited search result among all `search_result` content blocks in the request, in the order they appear across messages and tool results.

        Counted separately from `document_index`; server-side web search results are not included in this count.

        minimum: 0

      - `source: string`

      - `start_block_index: number`

        0-based index of the first cited block in the source's `content` array.

        minimum: 0

      - `title: string or null`

### Beta Text Citation

- `BetaTextCitation = BetaCitationCharLocation or BetaCitationPageLocation or BetaCitationContentBlockLocation or 2 more`

  - `BetaCitationCharLocation object`

    - `type: "char_location"`

      default: char_location

    - `cited_text: string`

    - `document_index: number`

      minimum: 0

    - `document_title: string or null`

    - `end_char_index: number`

    - `file_id: string or null`

    - `start_char_index: number`

      minimum: 0

  - `BetaCitationPageLocation object`

    - `type: "page_location"`

      default: page_location

    - `cited_text: string`

    - `document_index: number`

      minimum: 0

    - `document_title: string or null`

    - `end_page_number: number`

    - `file_id: string or null`

    - `start_page_number: number`

      minimum: 1

  - `BetaCitationContentBlockLocation object`

    - `type: "content_block_location"`

      default: content_block_location

    - `cited_text: string`

      The full text of the cited block range, concatenated.

      Always equals the contents of `content[start_block_index:end_block_index]` joined together. The text block is the minimal citable unit; this field is never a substring of a single block. Not counted toward output tokens, and not counted toward input tokens when sent back in subsequent turns.

    - `document_index: number`

      minimum: 0

    - `document_title: string or null`

    - `end_block_index: number`

      Exclusive 0-based end index of the cited block range in the source's `content` array.

      Always greater than `start_block_index`; a single-block citation has `end_block_index = start_block_index + 1`.

    - `file_id: string or null`

    - `start_block_index: number`

      0-based index of the first cited block in the source's `content` array.

      minimum: 0

  - `BetaCitationsWebSearchResultLocation object`

    - `type: "web_search_result_location"`

      default: web_search_result_location

    - `cited_text: string`

    - `encrypted_index: string`

    - `title: string or null`

      maxLength: 512

    - `url: string`

  - `BetaCitationSearchResultLocation object`

    - `type: "search_result_location"`

      default: search_result_location

    - `cited_text: string`

      The full text of the cited block range, concatenated.

      Always equals the contents of `content[start_block_index:end_block_index]` joined together. The text block is the minimal citable unit; this field is never a substring of a single block. Not counted toward output tokens, and not counted toward input tokens when sent back in subsequent turns.

    - `end_block_index: number`

      Exclusive 0-based end index of the cited block range in the source's `content` array.

      Always greater than `start_block_index`; a single-block citation has `end_block_index = start_block_index + 1`.

    - `search_result_index: number`

      0-based index of the cited search result among all `search_result` content blocks in the request, in the order they appear across messages and tool results.

      Counted separately from `document_index`; server-side web search results are not included in this count.

      minimum: 0

    - `source: string`

    - `start_block_index: number`

      0-based index of the first cited block in the source's `content` array.

      minimum: 0

    - `title: string or null`

### Beta Text Citation Param

- `BetaTextCitationParam = BetaCitationCharLocationParam or BetaCitationPageLocationParam or BetaCitationContentBlockLocationParam or 2 more`

  - `BetaCitationCharLocationParam object`

    - `type: "char_location"`

    - `cited_text: string`

    - `document_index: number`

      minimum: 0

    - `document_title: string or null`

      minLength: 1, maxLength: 500

    - `end_char_index: number`

    - `start_char_index: number`

      minimum: 0

  - `BetaCitationPageLocationParam object`

    - `type: "page_location"`

    - `cited_text: string`

    - `document_index: number`

      minimum: 0

    - `document_title: string or null`

      minLength: 1, maxLength: 500

    - `end_page_number: number`

    - `start_page_number: number`

      minimum: 1

  - `BetaCitationContentBlockLocationParam object`

    - `type: "content_block_location"`

    - `cited_text: string`

      The full text of the cited block range, concatenated.

      Always equals the contents of `content[start_block_index:end_block_index]` joined together. The text block is the minimal citable unit; this field is never a substring of a single block. Not counted toward output tokens, and not counted toward input tokens when sent back in subsequent turns.

    - `document_index: number`

      minimum: 0

    - `document_title: string or null`

      minLength: 1, maxLength: 500

    - `end_block_index: number`

      Exclusive 0-based end index of the cited block range in the source's `content` array.

      Always greater than `start_block_index`; a single-block citation has `end_block_index = start_block_index + 1`.

    - `start_block_index: number`

      0-based index of the first cited block in the source's `content` array.

      minimum: 0

  - `BetaCitationWebSearchResultLocationParam object`

    - `type: "web_search_result_location"`

    - `cited_text: string`

    - `encrypted_index: string`

    - `title: string or null`

      minLength: 1, maxLength: 512

    - `url: string`

      minLength: 1

  - `BetaCitationSearchResultLocationParam object`

    - `type: "search_result_location"`

    - `cited_text: string`

      The full text of the cited block range, concatenated.

      Always equals the contents of `content[start_block_index:end_block_index]` joined together. The text block is the minimal citable unit; this field is never a substring of a single block. Not counted toward output tokens, and not counted toward input tokens when sent back in subsequent turns.

    - `end_block_index: number`

      Exclusive 0-based end index of the cited block range in the source's `content` array.

      Always greater than `start_block_index`; a single-block citation has `end_block_index = start_block_index + 1`.

    - `search_result_index: number`

      0-based index of the cited search result among all `search_result` content blocks in the request, in the order they appear across messages and tool results.

      Counted separately from `document_index`; server-side web search results are not included in this count.

      minimum: 0

    - `source: string`

    - `start_block_index: number`

      0-based index of the first cited block in the source's `content` array.

      minimum: 0

    - `title: string or null`

### Beta Text Delta

- `BetaTextDelta object`

  - `type: "text_delta"`

    default: text_delta

  - `text: string`

### Beta Text Editor Code Execution Create Result Block

- `BetaTextEditorCodeExecutionCreateResultBlock object`

  - `type: "text_editor_code_execution_create_result"`

    default: text_editor_code_execution_create_result

  - `is_file_update: boolean`

### Beta Text Editor Code Execution Create Result Block Param

- `BetaTextEditorCodeExecutionCreateResultBlockParam object`

  - `type: "text_editor_code_execution_create_result"`

  - `is_file_update: boolean`

### Beta Text Editor Code Execution Str Replace Result Block

- `BetaTextEditorCodeExecutionStrReplaceResultBlock object`

  - `type: "text_editor_code_execution_str_replace_result"`

    default: text_editor_code_execution_str_replace_result

  - `lines: array of string or null`

  - `new_lines: number or null`

  - `new_start: number or null`

  - `old_lines: number or null`

  - `old_start: number or null`

### Beta Text Editor Code Execution Str Replace Result Block Param

- `BetaTextEditorCodeExecutionStrReplaceResultBlockParam object`

  - `type: "text_editor_code_execution_str_replace_result"`

  - `lines: optional array of string or null`

  - `new_lines: optional number or null`

  - `new_start: optional number or null`

  - `old_lines: optional number or null`

  - `old_start: optional number or null`

### Beta Text Editor Code Execution Tool Result Block

- `BetaTextEditorCodeExecutionToolResultBlock object`

  - `type: "text_editor_code_execution_tool_result"`

    default: text_editor_code_execution_tool_result

  - `content: BetaTextEditorCodeExecutionToolResultErrorObject or BetaTextEditorCodeExecutionViewResultBlock or BetaTextEditorCodeExecutionCreateResultBlock or BetaTextEditorCodeExecutionStrReplaceResultBlock`

    - `BetaTextEditorCodeExecutionToolResultErrorObject object`

      - `type: "text_editor_code_execution_tool_result_error"`

        default: text_editor_code_execution_tool_result_error

      - `error_code: "invalid_tool_input" or "unavailable" or "too_many_requests" or 2 more`

        - `"invalid_tool_input"`

        - `"unavailable"`

        - `"too_many_requests"`

        - `"execution_time_exceeded"`

        - `"file_not_found"`

      - `error_message: string or null`

    - `BetaTextEditorCodeExecutionViewResultBlock object`

      - `type: "text_editor_code_execution_view_result"`

        default: text_editor_code_execution_view_result

      - `content: string`

      - `file_type: "text" or "image" or "pdf"`

        - `"text"`

        - `"image"`

        - `"pdf"`

      - `num_lines: number or null`

      - `start_line: number or null`

      - `total_lines: number or null`

    - `BetaTextEditorCodeExecutionCreateResultBlock object`

      - `type: "text_editor_code_execution_create_result"`

        default: text_editor_code_execution_create_result

      - `is_file_update: boolean`

    - `BetaTextEditorCodeExecutionStrReplaceResultBlock object`

      - `type: "text_editor_code_execution_str_replace_result"`

        default: text_editor_code_execution_str_replace_result

      - `lines: array of string or null`

      - `new_lines: number or null`

      - `new_start: number or null`

      - `old_lines: number or null`

      - `old_start: number or null`

  - `tool_use_id: string`

    pattern: ^srvtoolu_[a-zA-Z0-9_]+$

### Beta Text Editor Code Execution Tool Result Block Param

- `BetaTextEditorCodeExecutionToolResultBlockParam object`

  - `type: "text_editor_code_execution_tool_result"`

  - `content: BetaTextEditorCodeExecutionToolResultErrorParam or BetaTextEditorCodeExecutionViewResultBlockParam or BetaTextEditorCodeExecutionCreateResultBlockParam or BetaTextEditorCodeExecutionStrReplaceResultBlockParam`

    - `BetaTextEditorCodeExecutionToolResultErrorParam object`

      - `type: "text_editor_code_execution_tool_result_error"`

      - `error_code: "invalid_tool_input" or "unavailable" or "too_many_requests" or 2 more`

        - `"invalid_tool_input"`

        - `"unavailable"`

        - `"too_many_requests"`

        - `"execution_time_exceeded"`

        - `"file_not_found"`

      - `error_message: optional string or null`

    - `BetaTextEditorCodeExecutionViewResultBlockParam object`

      - `type: "text_editor_code_execution_view_result"`

      - `content: string`

      - `file_type: "text" or "image" or "pdf"`

        - `"text"`

        - `"image"`

        - `"pdf"`

      - `num_lines: optional number or null`

      - `start_line: optional number or null`

      - `total_lines: optional number or null`

    - `BetaTextEditorCodeExecutionCreateResultBlockParam object`

      - `type: "text_editor_code_execution_create_result"`

      - `is_file_update: boolean`

    - `BetaTextEditorCodeExecutionStrReplaceResultBlockParam object`

      - `type: "text_editor_code_execution_str_replace_result"`

      - `lines: optional array of string or null`

      - `new_lines: optional number or null`

      - `new_start: optional number or null`

      - `old_lines: optional number or null`

      - `old_start: optional number or null`

  - `tool_use_id: string`

    pattern: ^srvtoolu_[a-zA-Z0-9_]+$

  - `cache_control: optional BetaCacheControlEphemeral or null`

    Create a cache control breakpoint at this content block.

    - `type: "ephemeral"`

    - `ttl: optional "5m" or "1h"`

      The time-to-live for the cache control breakpoint.

      This may be one the following values:

      - `5m`: 5 minutes
      - `1h`: 1 hour

      Defaults to `5m`. See [prompt caching pricing](https://platform.claude.com/docs/en/build-with-claude/prompt-caching?sdk=http) for details.

      - `"5m"`

      - `"1h"`

### Beta Text Editor Code Execution Tool Result Error Object

- `BetaTextEditorCodeExecutionToolResultErrorObject object`

  - `type: "text_editor_code_execution_tool_result_error"`

    default: text_editor_code_execution_tool_result_error

  - `error_code: "invalid_tool_input" or "unavailable" or "too_many_requests" or 2 more`

    - `"invalid_tool_input"`

    - `"unavailable"`

    - `"too_many_requests"`

    - `"execution_time_exceeded"`

    - `"file_not_found"`

  - `error_message: string or null`

### Beta Text Editor Code Execution Tool Result Error Param

- `BetaTextEditorCodeExecutionToolResultErrorParam object`

  - `type: "text_editor_code_execution_tool_result_error"`

  - `error_code: "invalid_tool_input" or "unavailable" or "too_many_requests" or 2 more`

    - `"invalid_tool_input"`

    - `"unavailable"`

    - `"too_many_requests"`

    - `"execution_time_exceeded"`

    - `"file_not_found"`

  - `error_message: optional string or null`

### Beta Text Editor Code Execution View Result Block

- `BetaTextEditorCodeExecutionViewResultBlock object`

  - `type: "text_editor_code_execution_view_result"`

    default: text_editor_code_execution_view_result

  - `content: string`

  - `file_type: "text" or "image" or "pdf"`

    - `"text"`

    - `"image"`

    - `"pdf"`

  - `num_lines: number or null`

  - `start_line: number or null`

  - `total_lines: number or null`

### Beta Text Editor Code Execution View Result Block Param

- `BetaTextEditorCodeExecutionViewResultBlockParam object`

  - `type: "text_editor_code_execution_view_result"`

  - `content: string`

  - `file_type: "text" or "image" or "pdf"`

    - `"text"`

    - `"image"`

    - `"pdf"`

  - `num_lines: optional number or null`

  - `start_line: optional number or null`

  - `total_lines: optional number or null`

### Beta Thinking Block

- `BetaThinkingBlock object`

  - `type: "thinking"`

    default: thinking

  - `signature: string`

    A value used to verify that this thinking block was generated by Claude when it is passed back to the API.

    This is an opaque field and should not be interpreted or parsed. When passing thinking blocks back to the API (required when using tools with extended thinking), pass them back exactly as received, with this field intact.

    See [extended thinking](https://platform.claude.com/docs/en/build-with-claude/extended-thinking?sdk=http) for details.

  - `thinking: string`

    The text of Claude's thinking process for this block.

### Beta Thinking Block Binding

- `BetaThinkingBlockBinding object`

  Controls for block binding: what happens when a thinking block this
  request sends back fails the conversation check. Every field is optional;
  an empty object means every default.

  - `prefix_mismatch_behavior: optional BetaThinkingPrefixMismatchBehavior or null`

    "error" (default) | "drop_block". What happens when a thinking block in `messages` fails the conversation check (it was created in a different conversation, or the messages before it have changed since). "error" fails the request with a 400 error. "drop_block" removes the failing blocks and the request proceeds; each removal is reported in `input_transformations`.

    - `"error"`

    - `"drop_block"`

### Beta Thinking Block Param

- `BetaThinkingBlockParam object`

  - `type: "thinking"`

  - `signature: string`

    The `signature` value of this thinking block, exactly as returned by the API in a previous response. Used to verify that the block was generated by Claude.

    Thinking blocks must be passed back unmodified and in their original order; a modified block results in a 400 `invalid_request_error`.

  - `thinking: string`

    The `thinking` text of this block as returned by the API.

### Beta Thinking Config Adaptive

- `BetaThinkingConfigAdaptive object`

  - `type: "adaptive"`

  - `block_binding: optional BetaThinkingBlockBinding or null`

    Controls for block binding: what happens when a thinking block this request sends back fails the conversation check. `null`, absent or an empty object means every default.

    - `prefix_mismatch_behavior: optional BetaThinkingPrefixMismatchBehavior or null`

      "error" (default) | "drop_block". What happens when a thinking block in `messages` fails the conversation check (it was created in a different conversation, or the messages before it have changed since). "error" fails the request with a 400 error. "drop_block" removes the failing blocks and the request proceeds; each removal is reported in `input_transformations`.

      - `"error"`

      - `"drop_block"`

  - `display: optional "summarized" or "omitted" or "updates" or "titles" or null`

    Controls how thinking content appears in the response. When set to `summarized`, thinking is returned normally. When set to `omitted`, thinking content is redacted but a signature is returned for multi-turn continuity. The default depends on the model; see [Controlling thinking display](https://platform.claude.com/docs/en/build-with-claude/thinking?sdk=http#controlling-thinking-display).

    - `"summarized"`

    - `"omitted"`

    - `"updates"`

    - `"titles"`

### Beta Thinking Config Between Tools

- `BetaThinkingConfigBetweenTools object`

  - `type: "between_tools"`

### Beta Thinking Config Disabled

- `BetaThinkingConfigDisabled object`

  - `type: "disabled"`

### Beta Thinking Config Enabled

- `BetaThinkingConfigEnabled object`

  - `type: "enabled"`

  - `budget_tokens: number`

    Determines how many tokens Claude can use for its internal reasoning process. Larger budgets can enable more thorough analysis for complex problems, improving response quality.

    Must be ≥1024 and less than `max_tokens`.

    See [extended thinking](https://platform.claude.com/docs/en/build-with-claude/extended-thinking?sdk=http) for details.

    minimum: 1024

  - `block_binding: optional BetaThinkingBlockBinding or null`

    Controls for block binding: what happens when a thinking block this request sends back fails the conversation check. `null`, absent or an empty object means every default.

    - `prefix_mismatch_behavior: optional BetaThinkingPrefixMismatchBehavior or null`

      "error" (default) | "drop_block". What happens when a thinking block in `messages` fails the conversation check (it was created in a different conversation, or the messages before it have changed since). "error" fails the request with a 400 error. "drop_block" removes the failing blocks and the request proceeds; each removal is reported in `input_transformations`.

      - `"error"`

      - `"drop_block"`

  - `display: optional "summarized" or "omitted" or "updates" or "titles" or null`

    Controls how thinking content appears in the response. When set to `summarized`, thinking is returned normally. When set to `omitted`, thinking content is redacted but a signature is returned for multi-turn continuity. The default depends on the model; see [Controlling thinking display](https://platform.claude.com/docs/en/build-with-claude/thinking?sdk=http#controlling-thinking-display).

    - `"summarized"`

    - `"omitted"`

    - `"updates"`

    - `"titles"`

### Beta Thinking Config Param

- `BetaThinkingConfigParam = BetaThinkingConfigEnabled or BetaThinkingConfigDisabled or BetaThinkingConfigBetweenTools or BetaThinkingConfigAdaptive`

  Configuration for Claude's thinking.

  With `{"type": "adaptive"}`, Claude decides when and how much to think. With `{"type": "enabled"}` (manual extended thinking), you set a `budget_tokens` of at least 1,024. Thinking tokens count toward your `max_tokens` limit.

  Which `type` values are accepted, and what happens when you omit `thinking`, depend on the model. See [thinking](https://platform.claude.com/docs/en/build-with-claude/thinking?sdk=http#configuring-thinking) for each model's behavior.

  - `BetaThinkingConfigEnabled object`

    - `type: "enabled"`

    - `budget_tokens: number`

      Determines how many tokens Claude can use for its internal reasoning process. Larger budgets can enable more thorough analysis for complex problems, improving response quality.

      Must be ≥1024 and less than `max_tokens`.

      See [extended thinking](https://platform.claude.com/docs/en/build-with-claude/extended-thinking?sdk=http) for details.

      minimum: 1024

    - `block_binding: optional BetaThinkingBlockBinding or null`

      Controls for block binding: what happens when a thinking block this request sends back fails the conversation check. `null`, absent or an empty object means every default.

      - `prefix_mismatch_behavior: optional BetaThinkingPrefixMismatchBehavior or null`

        "error" (default) | "drop_block". What happens when a thinking block in `messages` fails the conversation check (it was created in a different conversation, or the messages before it have changed since). "error" fails the request with a 400 error. "drop_block" removes the failing blocks and the request proceeds; each removal is reported in `input_transformations`.

        - `"error"`

        - `"drop_block"`

    - `display: optional "summarized" or "omitted" or "updates" or "titles" or null`

      Controls how thinking content appears in the response. When set to `summarized`, thinking is returned normally. When set to `omitted`, thinking content is redacted but a signature is returned for multi-turn continuity. The default depends on the model; see [Controlling thinking display](https://platform.claude.com/docs/en/build-with-claude/thinking?sdk=http#controlling-thinking-display).

      - `"summarized"`

      - `"omitted"`

      - `"updates"`

      - `"titles"`

  - `BetaThinkingConfigDisabled object`

    - `type: "disabled"`

  - `BetaThinkingConfigBetweenTools object`

    - `type: "between_tools"`

  - `BetaThinkingConfigAdaptive object`

    - `type: "adaptive"`

    - `block_binding: optional BetaThinkingBlockBinding or null`

      Controls for block binding: what happens when a thinking block this request sends back fails the conversation check. `null`, absent or an empty object means every default.

    - `display: optional "summarized" or "omitted" or "updates" or "titles" or null`

      Controls how thinking content appears in the response. When set to `summarized`, thinking is returned normally. When set to `omitted`, thinking content is redacted but a signature is returned for multi-turn continuity. The default depends on the model; see [Controlling thinking display](https://platform.claude.com/docs/en/build-with-claude/thinking?sdk=http#controlling-thinking-display).

      - `"summarized"`

      - `"omitted"`

      - `"updates"`

      - `"titles"`

### Beta Thinking Delta

- `BetaThinkingDelta object`

  - `type: "thinking_delta"`

    default: thinking_delta

  - `estimated_tokens: number or null`

    Estimated number of thinking tokens generated since the previous count in this response. Sum the values across the response's `thinking_delta` events for a progress indicator. Present whenever the `thinking-token-count-2026-05-13` beta is set; `null` unless thinking text is being withheld (for example, when `thinking.display` is `"omitted"`) and a count is due. Each count is a non-negative multiple of a fixed quantum and the cadence is rate-limited, so this is a deliberately lossy display hint, not a billable count; `usage.output_tokens` remains authoritative.

  - `thinking: string`

    The incremental `thinking` text for this content block. Concatenate the `thinking` values of successive `thinking_delta` events to assemble the block's full `thinking` value.

### Beta Thinking Dropped Input Transformation

- `BetaThinkingDroppedInputTransformation object`

  - `type: "thinking_dropped"`

    Always `thinking_dropped` for this entry type.

    default: thinking_dropped

  - `path: string`

    Where the removed block was in your request, as `messages.{i}.content.{j}`:
    `i` indexes the `messages` array you sent and `j` that message's `content`
    array — the same form error messages use.

  - `reason: "model_binding_mismatch" or "prefix_binding_mismatch" or "organization_binding_mismatch" or "end_user_binding_mismatch"`

    Which binding check removed the block: `model_binding_mismatch` — it was
    created by a model whose reasoning the requested model may not read;
    `prefix_binding_mismatch` — the conversation before it differs from the
    conversation it was created in (the rest of that turn's consecutive thinking
    blocks are removed with it, each with this reason);
    `organization_binding_mismatch` — it was created under a different
    organization (an Anthropic organization, AWS account or Google Cloud project)
    and this organization is not one of its additional organizations;
    `end_user_binding_mismatch` — it was created for a different end user, or
    was removed by the consumer-organization binding. A block that would fail
    several checks reports one reason, in this order of precedence:
    `organization_binding_mismatch`, `end_user_binding_mismatch`,
    `model_binding_mismatch`, `prefix_binding_mismatch`.

    - `"model_binding_mismatch"`

    - `"prefix_binding_mismatch"`

    - `"organization_binding_mismatch"`

    - `"end_user_binding_mismatch"`

### Beta Thinking Mismatch Allowed Input Transformation

- `BetaThinkingMismatchAllowedInputTransformation object`

  - `type: "thinking_mismatch_allowed"`

    Always `thinking_mismatch_allowed` for this entry type.

    default: thinking_mismatch_allowed

  - `path: string`

    Where the block is in your request, as `messages.{i}.content.{j}`:
    `i` indexes the `messages` array you sent and `j` that message's `content`
    array — the same form error messages use.

  - `reason: "model_binding_mismatch" or "prefix_binding_mismatch" or "organization_binding_mismatch" or "end_user_binding_mismatch"`

    Which binding check the block failed; the block was shown to the model all
    the same. Always `prefix_binding_mismatch` today — the conversation before
    the block differs from the conversation it was created in, or the block
    carries no record of one on a model that requires it. Were the check
    enforced for this request, the block would have been removed or the request
    rejected (`thinking.block_binding.prefix_mismatch_behavior`). A removal also
    takes the rest of that turn's consecutive thinking blocks, whereas here each
    block is checked on its own, so `thinking_mismatch_allowed` entries are a
    lower bound on what enforcement would remove.

    - `"model_binding_mismatch"`

    - `"prefix_binding_mismatch"`

    - `"organization_binding_mismatch"`

    - `"end_user_binding_mismatch"`

### Beta Thinking Prefix Mismatch Behavior

- `BetaThinkingPrefixMismatchBehavior = "error" or "drop_block"`

  What happens when a thinking block in `messages` fails the conversation
  check: it was created in a different conversation, or the messages before
  it have changed since. `"error"` (the default) fails the request with a
  400 error. `"drop_block"` removes the failing blocks and the request
  proceeds; the model no longer sees the dropped reasoning.

  - `"error"`

  - `"drop_block"`

### Beta Thinking Turns

- `BetaThinkingTurns object`

  - `type: "thinking_turns"`

  - `value: number`

    minimum: 1

### Beta Thread Continue Params

- `BetaThreadContinueParams object`

  Resume from the response named by `previous_message_id`.

  - `type: "continue"`

  - `previous_message_id: string`

    The `id` of the previous response in this Thread.

### Beta Thread Create Params

- `BetaThreadCreateParams object`

  Start holding conversation state under this response's `id`.

  - `type: "create"`

### Beta Token Task Budget

- `BetaTokenTaskBudget object`

  User-configurable total token budget across contexts.

  - `type: "tokens"`

    The budget type. Currently only 'tokens' is supported.

  - `total: number`

    Total token budget across all contexts in the session.

    minimum: 1024

  - `remaining: optional number or null`

    Remaining tokens in the budget. Use this to track usage across contexts when implementing compaction client-side. Defaults to total if not provided.

    minimum: 0

### Beta Tool

- `BetaTool object`

  - `type: optional "custom" or null`

  - `input_schema: object`

    [JSON schema](https://json-schema.org/draft/2020-12) for this tool's input.

    This defines the shape of the `input` that your tool accepts and that the model will produce.

    - `type: "object"`

    - `properties: optional map[unknown] or null`

    - `required: optional array of string or null`

  - `name: string`

    Name of the tool.

    This is how the tool will be called by the model and in `tool_use` blocks.

    minLength: 1, maxLength: 128, pattern: ^[a-zA-Z0-9_-]{1,128}$

  - `allowed_callers: optional array of "direct" or "code_execution_20250825" or "code_execution_20260120" or "code_execution_20260521"`

    - `"direct"`

    - `"code_execution_20250825"`

    - `"code_execution_20260120"`

    - `"code_execution_20260521"`

  - `cache_control: optional BetaCacheControlEphemeral or null`

    Create a cache control breakpoint at this content block.

    - `type: "ephemeral"`

    - `ttl: optional "5m" or "1h"`

      The time-to-live for the cache control breakpoint.

      This may be one the following values:

      - `5m`: 5 minutes
      - `1h`: 1 hour

      Defaults to `5m`. See [prompt caching pricing](https://platform.claude.com/docs/en/build-with-claude/prompt-caching?sdk=http) for details.

      - `"5m"`

      - `"1h"`

  - `defer_loading: optional boolean`

    If true, tool will not be included in initial system prompt. Only loaded when returned via tool_reference from tool search.

  - `description: optional string`

    Description of what this tool does.

    Tool descriptions should be as detailed as possible. The more information that the model has about what the tool is and how to use it, the better it will perform. You can use natural language descriptions to reinforce important aspects of the tool input JSON schema.

  - `eager_input_streaming: optional boolean or null`

    Enable eager input streaming for this tool. When true, tool input parameters will be streamed incrementally as they are generated, and types will be inferred on-the-fly rather than buffering the full JSON output. When false, streaming is disabled for this tool even if the fine-grained-tool-streaming beta is active. When null (default), uses the default behavior based on beta headers.

  - `input_examples: optional array of map[unknown]`

  - `strict: optional boolean`

    When true, guarantees schema validation on tool names and inputs

### Beta Tool Bash 20241022

- `BetaToolBash20241022 object`

  - `type: "bash_20241022"`

  - `name: "bash"`

    Name of the tool.

    This is how the tool will be called by the model and in `tool_use` blocks.

  - `allowed_callers: optional array of "direct" or "code_execution_20250825" or "code_execution_20260120" or "code_execution_20260521"`

    - `"direct"`

    - `"code_execution_20250825"`

    - `"code_execution_20260120"`

    - `"code_execution_20260521"`

  - `cache_control: optional BetaCacheControlEphemeral or null`

    Create a cache control breakpoint at this content block.

    - `type: "ephemeral"`

    - `ttl: optional "5m" or "1h"`

      The time-to-live for the cache control breakpoint.

      This may be one the following values:

      - `5m`: 5 minutes
      - `1h`: 1 hour

      Defaults to `5m`. See [prompt caching pricing](https://platform.claude.com/docs/en/build-with-claude/prompt-caching?sdk=http) for details.

      - `"5m"`

      - `"1h"`

  - `defer_loading: optional boolean`

    If true, tool will not be included in initial system prompt. Only loaded when returned via tool_reference from tool search.

  - `input_examples: optional array of map[unknown]`

  - `strict: optional boolean`

    When true, guarantees schema validation on tool names and inputs

### Beta Tool Bash 20250124

- `BetaToolBash20250124 object`

  - `type: "bash_20250124"`

  - `name: "bash"`

    Name of the tool.

    This is how the tool will be called by the model and in `tool_use` blocks.

  - `allowed_callers: optional array of "direct" or "code_execution_20250825" or "code_execution_20260120" or "code_execution_20260521"`

    - `"direct"`

    - `"code_execution_20250825"`

    - `"code_execution_20260120"`

    - `"code_execution_20260521"`

  - `cache_control: optional BetaCacheControlEphemeral or null`

    Create a cache control breakpoint at this content block.

    - `type: "ephemeral"`

    - `ttl: optional "5m" or "1h"`

      The time-to-live for the cache control breakpoint.

      This may be one the following values:

      - `5m`: 5 minutes
      - `1h`: 1 hour

      Defaults to `5m`. See [prompt caching pricing](https://platform.claude.com/docs/en/build-with-claude/prompt-caching?sdk=http) for details.

      - `"5m"`

      - `"1h"`

  - `defer_loading: optional boolean`

    If true, tool will not be included in initial system prompt. Only loaded when returned via tool_reference from tool search.

  - `input_examples: optional array of map[unknown]`

  - `strict: optional boolean`

    When true, guarantees schema validation on tool names and inputs

### Beta Tool Change MCP Tool Reference

- `BetaToolChangeMCPToolReference object`

  Reference to a single MCP tool by its server and remote name; the
  same `server_name`/`name` pair `mcp_tool_use` carries.

  - `type: "mcp_tool_reference"`

  - `name: string`

  - `server_name: string`

### Beta Tool Change MCP Toolset Reference

- `BetaToolChangeMCPToolsetReference object`

  Reference to every tool in the named MCP server's toolset.

  - `type: "mcp_toolset_reference"`

  - `server_name: string`

### Beta Tool Change Tool Definition

- `BetaToolChangeToolDefinition object`

  A tool defined by value, as a `compaction` block's `tool_changes` entry
  reports it: `definition` is the tool's definition as it was sent, in the
  form of a `tools` entry, without `cache_control`. Send it back unchanged
  with the block.

  - `type: "tool_definition"`

    default: tool_definition

  - `definition: BetaResponseToolUnion`

    - `BetaResponseTool object`

      A custom tool definition, as sent.

      - `type: optional "custom" or null`

      - `input_schema: BetaResponseToolInputSchema`

        [JSON schema](https://json-schema.org/draft/2020-12) for this tool's input.

        This defines the shape of the `input` that your tool accepts and that the model will produce.

        - `type: "object"`

        - `properties: optional map[unknown] or null`

        - `required: optional array of string or null`

      - `name: string`

        Name of the tool.

        This is how the tool will be called by the model and in `tool_use` blocks.

        minLength: 1, maxLength: 128, pattern: ^[a-zA-Z0-9_-]{1,128}$

      - `allowed_callers: optional array of "direct" or "code_execution_20250825" or "code_execution_20260120" or "code_execution_20260521"`

        - `"direct"`

        - `"code_execution_20250825"`

        - `"code_execution_20260120"`

        - `"code_execution_20260521"`

      - `defer_loading: optional boolean`

        If true, tool will not be included in initial system prompt. Only loaded when returned via tool_reference from tool search.

      - `description: optional string`

        Description of what this tool does.

        Tool descriptions should be as detailed as possible. The more information that the model has about what the tool is and how to use it, the better it will perform. You can use natural language descriptions to reinforce important aspects of the tool input JSON schema.

      - `eager_input_streaming: optional boolean or null`

        Enable eager input streaming for this tool. When true, tool input parameters will be streamed incrementally as they are generated, and types will be inferred on-the-fly rather than buffering the full JSON output. When false, streaming is disabled for this tool even if the fine-grained-tool-streaming beta is active. When null (default), uses the default behavior based on beta headers.

      - `input_examples: optional array of map[unknown]`

      - `strict: optional boolean`

        When true, guarantees schema validation on tool names and inputs

    - `BetaToolBash20241022 object`

      - `type: "bash_20241022"`

      - `name: "bash"`

        Name of the tool.

        This is how the tool will be called by the model and in `tool_use` blocks.

      - `allowed_callers: optional array of "direct" or "code_execution_20250825" or "code_execution_20260120" or "code_execution_20260521"`

        - `"direct"`

        - `"code_execution_20250825"`

        - `"code_execution_20260120"`

        - `"code_execution_20260521"`

      - `cache_control: optional BetaCacheControlEphemeral or null`

        Create a cache control breakpoint at this content block.

        - `type: "ephemeral"`

        - `ttl: optional "5m" or "1h"`

          The time-to-live for the cache control breakpoint.

          This may be one the following values:

          - `5m`: 5 minutes
          - `1h`: 1 hour

          Defaults to `5m`. See [prompt caching pricing](https://platform.claude.com/docs/en/build-with-claude/prompt-caching?sdk=http) for details.

          - `"5m"`

          - `"1h"`

      - `defer_loading: optional boolean`

        If true, tool will not be included in initial system prompt. Only loaded when returned via tool_reference from tool search.

      - `input_examples: optional array of map[unknown]`

      - `strict: optional boolean`

        When true, guarantees schema validation on tool names and inputs

    - `BetaToolBash20250124 object`

      - `type: "bash_20250124"`

      - `name: "bash"`

        Name of the tool.

        This is how the tool will be called by the model and in `tool_use` blocks.

      - `allowed_callers: optional array of "direct" or "code_execution_20250825" or "code_execution_20260120" or "code_execution_20260521"`

        - `"direct"`

        - `"code_execution_20250825"`

        - `"code_execution_20260120"`

        - `"code_execution_20260521"`

      - `cache_control: optional BetaCacheControlEphemeral or null`

        Create a cache control breakpoint at this content block.

      - `defer_loading: optional boolean`

        If true, tool will not be included in initial system prompt. Only loaded when returned via tool_reference from tool search.

      - `input_examples: optional array of map[unknown]`

      - `strict: optional boolean`

        When true, guarantees schema validation on tool names and inputs

    - `BetaCodeExecutionTool20250522 object`

      - `type: "code_execution_20250522"`

      - `name: "code_execution"`

        Name of the tool.

        This is how the tool will be called by the model and in `tool_use` blocks.

      - `allowed_callers: optional array of "direct" or "code_execution_20250825" or "code_execution_20260120" or "code_execution_20260521"`

        - `"direct"`

        - `"code_execution_20250825"`

        - `"code_execution_20260120"`

        - `"code_execution_20260521"`

      - `cache_control: optional BetaCacheControlEphemeral or null`

        Create a cache control breakpoint at this content block.

      - `defer_loading: optional boolean`

        If true, tool will not be included in initial system prompt. Only loaded when returned via tool_reference from tool search.

      - `strict: optional boolean`

        When true, guarantees schema validation on tool names and inputs

    - `BetaCodeExecutionTool20250825 object`

      - `type: "code_execution_20250825"`

      - `name: "code_execution"`

        Name of the tool.

        This is how the tool will be called by the model and in `tool_use` blocks.

      - `allowed_callers: optional array of "direct" or "code_execution_20250825" or "code_execution_20260120" or "code_execution_20260521"`

        - `"direct"`

        - `"code_execution_20250825"`

        - `"code_execution_20260120"`

        - `"code_execution_20260521"`

      - `cache_control: optional BetaCacheControlEphemeral or null`

        Create a cache control breakpoint at this content block.

      - `defer_loading: optional boolean`

        If true, tool will not be included in initial system prompt. Only loaded when returned via tool_reference from tool search.

      - `strict: optional boolean`

        When true, guarantees schema validation on tool names and inputs

    - `BetaCodeExecutionTool20260120 object`

      A `tools` entry for the code execution tool, version `code_execution_20260120`. It adds REPL state persistence to version `code_execution_20250825`.

      REPL state persistence applies with programmatic tool calling. With it, the Python interpreter state, such as variable bindings, persists across requests that reuse the container.

      See the [code execution tool guide](https://platform.claude.com/docs/en/agents-and-tools/tool-use/code-execution-tool?sdk=http#tool-versions) to learn what each tool version adds.

      - `type: "code_execution_20260120"`

      - `name: "code_execution"`

        Name of the tool.

        This is how the tool will be called by the model and in `tool_use` blocks.

      - `allowed_callers: optional array of "direct" or "code_execution_20250825" or "code_execution_20260120" or "code_execution_20260521"`

        - `"direct"`

        - `"code_execution_20250825"`

        - `"code_execution_20260120"`

        - `"code_execution_20260521"`

      - `cache_control: optional BetaCacheControlEphemeral or null`

        Create a cache control breakpoint at this content block.

      - `defer_loading: optional boolean`

        If true, tool will not be included in initial system prompt. Only loaded when returned via tool_reference from tool search.

      - `strict: optional boolean`

        When true, guarantees schema validation on tool names and inputs

    - `BetaCodeExecutionTool20260521 object`

      Code execution tool with REPL state persistence.

      - `type: "code_execution_20260521"`

      - `name: "code_execution"`

        Name of the tool.

        This is how the tool will be called by the model and in `tool_use` blocks.

      - `allowed_callers: optional array of "direct" or "code_execution_20250825" or "code_execution_20260120" or "code_execution_20260521"`

        - `"direct"`

        - `"code_execution_20250825"`

        - `"code_execution_20260120"`

        - `"code_execution_20260521"`

      - `cache_control: optional BetaCacheControlEphemeral or null`

        Create a cache control breakpoint at this content block.

      - `defer_loading: optional boolean`

        If true, tool will not be included in initial system prompt. Only loaded when returned via tool_reference from tool search.

      - `strict: optional boolean`

        When true, guarantees schema validation on tool names and inputs

    - `BetaBrowserToolset20260801 object`

      The browser toolset: a single `tools[]` entry (carrying no
      `name`) that declares the browser tool family. The model is served
      the family's tool with any members disabled via `configs` removed
      from its schema.

      - `type: "browser_toolset_20260801"`

      - `cache_control: optional BetaCacheControlEphemeral or null`

        Create a cache control breakpoint at this content block.

      - `configs: optional BetaBrowserToolsetConfigs or null`

        Sparse per-member overrides, keyed by member name. Absent, null, and {} are equivalent; a member's defaults apply wherever its key is absent.

        - `type: optional BetaBrowserTypeConfig or null`

          `type`'s config overrides.

          - `defer_loading: optional boolean or null`

            Defer loading for this member. Must resolve to the same value on every enabled member of the toolset.

          - `enabled: optional boolean or null`

            Whether this member is offered to the model. Default is per member, per the toolset's documentation. A member whose enabled resolves false is withheld from the served schema.

        - `close_tab: optional BetaBrowserCloseTabConfig or null`

          `close_tab`'s config overrides.

          - `defer_loading: optional boolean or null`

            Defer loading for this member. Must resolve to the same value on every enabled member of the toolset.

          - `enabled: optional boolean or null`

            Whether this member is offered to the model. Default is per member, per the toolset's documentation. A member whose enabled resolves false is withheld from the served schema.

        - `double_click: optional BetaBrowserDoubleClickConfig or null`

          `double_click`'s config overrides.

          - `defer_loading: optional boolean or null`

            Defer loading for this member. Must resolve to the same value on every enabled member of the toolset.

          - `enabled: optional boolean or null`

            Whether this member is offered to the model. Default is per member, per the toolset's documentation. A member whose enabled resolves false is withheld from the served schema.

        - `file_upload: optional BetaBrowserFileUploadConfig or null`

          `file_upload`'s config overrides.

          - `defer_loading: optional boolean or null`

            Defer loading for this member. Must resolve to the same value on every enabled member of the toolset.

          - `enabled: optional boolean or null`

            Whether this member is offered to the model. Default is per member, per the toolset's documentation. A member whose enabled resolves false is withheld from the served schema.

        - `find: optional BetaBrowserFindConfig or null`

          `find`'s config overrides.

          - `defer_loading: optional boolean or null`

            Defer loading for this member. Must resolve to the same value on every enabled member of the toolset.

          - `enabled: optional boolean or null`

            Whether this member is offered to the model. Default is per member, per the toolset's documentation. A member whose enabled resolves false is withheld from the served schema.

        - `form_input: optional BetaBrowserFormInputConfig or null`

          `form_input`'s config overrides.

          - `defer_loading: optional boolean or null`

            Defer loading for this member. Must resolve to the same value on every enabled member of the toolset.

          - `enabled: optional boolean or null`

            Whether this member is offered to the model. Default is per member, per the toolset's documentation. A member whose enabled resolves false is withheld from the served schema.

        - `get_page_text: optional BetaBrowserGetPageTextConfig or null`

          `get_page_text`'s config overrides.

          - `defer_loading: optional boolean or null`

            Defer loading for this member. Must resolve to the same value on every enabled member of the toolset.

          - `enabled: optional boolean or null`

            Whether this member is offered to the model. Default is per member, per the toolset's documentation. A member whose enabled resolves false is withheld from the served schema.

        - `hold_key: optional BetaBrowserHoldKeyConfig or null`

          `hold_key`'s config overrides.

          - `defer_loading: optional boolean or null`

            Defer loading for this member. Must resolve to the same value on every enabled member of the toolset.

          - `enabled: optional boolean or null`

            Whether this member is offered to the model. Default is per member, per the toolset's documentation. A member whose enabled resolves false is withheld from the served schema.

        - `hover: optional BetaBrowserHoverConfig or null`

          `hover`'s config overrides.

          - `defer_loading: optional boolean or null`

            Defer loading for this member. Must resolve to the same value on every enabled member of the toolset.

          - `enabled: optional boolean or null`

            Whether this member is offered to the model. Default is per member, per the toolset's documentation. A member whose enabled resolves false is withheld from the served schema.

        - `javascript_exec: optional BetaBrowserJavaScriptExecConfig or null`

          `javascript_exec`'s config overrides.

          - `defer_loading: optional boolean or null`

            Defer loading for this member. Must resolve to the same value on every enabled member of the toolset.

          - `enabled: optional boolean or null`

            Whether this member is offered to the model. Default is per member, per the toolset's documentation. A member whose enabled resolves false is withheld from the served schema.

        - `key: optional BetaBrowserKeyConfig or null`

          `key`'s config overrides.

          - `defer_loading: optional boolean or null`

            Defer loading for this member. Must resolve to the same value on every enabled member of the toolset.

          - `enabled: optional boolean or null`

            Whether this member is offered to the model. Default is per member, per the toolset's documentation. A member whose enabled resolves false is withheld from the served schema.

        - `left_click: optional BetaBrowserLeftClickConfig or null`

          `left_click`'s config overrides.

          - `defer_loading: optional boolean or null`

            Defer loading for this member. Must resolve to the same value on every enabled member of the toolset.

          - `enabled: optional boolean or null`

            Whether this member is offered to the model. Default is per member, per the toolset's documentation. A member whose enabled resolves false is withheld from the served schema.

        - `left_click_drag: optional BetaBrowserLeftClickDragConfig or null`

          `left_click_drag`'s config overrides.

          - `defer_loading: optional boolean or null`

            Defer loading for this member. Must resolve to the same value on every enabled member of the toolset.

          - `enabled: optional boolean or null`

            Whether this member is offered to the model. Default is per member, per the toolset's documentation. A member whose enabled resolves false is withheld from the served schema.

        - `left_mouse_down: optional BetaBrowserLeftMouseDownConfig or null`

          `left_mouse_down`'s config overrides.

          - `defer_loading: optional boolean or null`

            Defer loading for this member. Must resolve to the same value on every enabled member of the toolset.

          - `enabled: optional boolean or null`

            Whether this member is offered to the model. Default is per member, per the toolset's documentation. A member whose enabled resolves false is withheld from the served schema.

        - `left_mouse_up: optional BetaBrowserLeftMouseUpConfig or null`

          `left_mouse_up`'s config overrides.

          - `defer_loading: optional boolean or null`

            Defer loading for this member. Must resolve to the same value on every enabled member of the toolset.

          - `enabled: optional boolean or null`

            Whether this member is offered to the model. Default is per member, per the toolset's documentation. A member whose enabled resolves false is withheld from the served schema.

        - `list_tabs: optional BetaBrowserListTabsConfig or null`

          `list_tabs`'s config overrides.

          - `defer_loading: optional boolean or null`

            Defer loading for this member. Must resolve to the same value on every enabled member of the toolset.

          - `enabled: optional boolean or null`

            Whether this member is offered to the model. Default is per member, per the toolset's documentation. A member whose enabled resolves false is withheld from the served schema.

        - `middle_click: optional BetaBrowserMiddleClickConfig or null`

          `middle_click`'s config overrides.

          - `defer_loading: optional boolean or null`

            Defer loading for this member. Must resolve to the same value on every enabled member of the toolset.

          - `enabled: optional boolean or null`

            Whether this member is offered to the model. Default is per member, per the toolset's documentation. A member whose enabled resolves false is withheld from the served schema.

        - `mouse_move: optional BetaBrowserMouseMoveConfig or null`

          `mouse_move`'s config overrides.

          - `defer_loading: optional boolean or null`

            Defer loading for this member. Must resolve to the same value on every enabled member of the toolset.

          - `enabled: optional boolean or null`

            Whether this member is offered to the model. Default is per member, per the toolset's documentation. A member whose enabled resolves false is withheld from the served schema.

        - `navigate: optional BetaBrowserNavigateConfig or null`

          `navigate`'s config overrides.

          - `defer_loading: optional boolean or null`

            Defer loading for this member. Must resolve to the same value on every enabled member of the toolset.

          - `enabled: optional boolean or null`

            Whether this member is offered to the model. Default is per member, per the toolset's documentation. A member whose enabled resolves false is withheld from the served schema.

        - `new_tab: optional BetaBrowserNewTabConfig or null`

          `new_tab`'s config overrides.

          - `defer_loading: optional boolean or null`

            Defer loading for this member. Must resolve to the same value on every enabled member of the toolset.

          - `enabled: optional boolean or null`

            Whether this member is offered to the model. Default is per member, per the toolset's documentation. A member whose enabled resolves false is withheld from the served schema.

        - `read_console: optional BetaBrowserReadConsoleConfig or null`

          `read_console`'s config overrides.

          - `defer_loading: optional boolean or null`

            Defer loading for this member. Must resolve to the same value on every enabled member of the toolset.

          - `enabled: optional boolean or null`

            Whether this member is offered to the model. Default is per member, per the toolset's documentation. A member whose enabled resolves false is withheld from the served schema.

        - `read_network: optional BetaBrowserReadNetworkConfig or null`

          `read_network`'s config overrides.

          - `defer_loading: optional boolean or null`

            Defer loading for this member. Must resolve to the same value on every enabled member of the toolset.

          - `enabled: optional boolean or null`

            Whether this member is offered to the model. Default is per member, per the toolset's documentation. A member whose enabled resolves false is withheld from the served schema.

        - `read_page: optional BetaBrowserReadPageConfig or null`

          `read_page`'s config overrides.

          - `defer_loading: optional boolean or null`

            Defer loading for this member. Must resolve to the same value on every enabled member of the toolset.

          - `enabled: optional boolean or null`

            Whether this member is offered to the model. Default is per member, per the toolset's documentation. A member whose enabled resolves false is withheld from the served schema.

        - `right_click: optional BetaBrowserRightClickConfig or null`

          `right_click`'s config overrides.

          - `defer_loading: optional boolean or null`

            Defer loading for this member. Must resolve to the same value on every enabled member of the toolset.

          - `enabled: optional boolean or null`

            Whether this member is offered to the model. Default is per member, per the toolset's documentation. A member whose enabled resolves false is withheld from the served schema.

        - `screenshot: optional BetaBrowserScreenshotConfig or null`

          `screenshot`'s config overrides.

          - `defer_loading: optional boolean or null`

            Defer loading for this member. Must resolve to the same value on every enabled member of the toolset.

          - `enabled: optional boolean or null`

            Whether this member is offered to the model. Default is per member, per the toolset's documentation. A member whose enabled resolves false is withheld from the served schema.

        - `scroll: optional BetaBrowserScrollConfig or null`

          `scroll`'s config overrides.

          - `defer_loading: optional boolean or null`

            Defer loading for this member. Must resolve to the same value on every enabled member of the toolset.

          - `enabled: optional boolean or null`

            Whether this member is offered to the model. Default is per member, per the toolset's documentation. A member whose enabled resolves false is withheld from the served schema.

        - `scroll_to: optional BetaBrowserScrollToConfig or null`

          `scroll_to`'s config overrides.

          - `defer_loading: optional boolean or null`

            Defer loading for this member. Must resolve to the same value on every enabled member of the toolset.

          - `enabled: optional boolean or null`

            Whether this member is offered to the model. Default is per member, per the toolset's documentation. A member whose enabled resolves false is withheld from the served schema.

        - `switch_tab: optional BetaBrowserSwitchTabConfig or null`

          `switch_tab`'s config overrides.

          - `defer_loading: optional boolean or null`

            Defer loading for this member. Must resolve to the same value on every enabled member of the toolset.

          - `enabled: optional boolean or null`

            Whether this member is offered to the model. Default is per member, per the toolset's documentation. A member whose enabled resolves false is withheld from the served schema.

        - `triple_click: optional BetaBrowserTripleClickConfig or null`

          `triple_click`'s config overrides.

          - `defer_loading: optional boolean or null`

            Defer loading for this member. Must resolve to the same value on every enabled member of the toolset.

          - `enabled: optional boolean or null`

            Whether this member is offered to the model. Default is per member, per the toolset's documentation. A member whose enabled resolves false is withheld from the served schema.

        - `wait: optional BetaBrowserWaitConfig or null`

          `wait`'s config overrides.

          - `defer_loading: optional boolean or null`

            Defer loading for this member. Must resolve to the same value on every enabled member of the toolset.

          - `enabled: optional boolean or null`

            Whether this member is offered to the model. Default is per member, per the toolset's documentation. A member whose enabled resolves false is withheld from the served schema.

        - `zoom: optional BetaBrowserZoomConfig or null`

          `zoom`'s config overrides.

          - `defer_loading: optional boolean or null`

            Defer loading for this member. Must resolve to the same value on every enabled member of the toolset.

          - `enabled: optional boolean or null`

            Whether this member is offered to the model. Default is per member, per the toolset's documentation. A member whose enabled resolves false is withheld from the served schema.

    - `BetaToolComputerUse20241022 object`

      - `type: "computer_20241022"`

      - `display_height_px: number`

        The height of the display in pixels.

        minimum: 1

      - `display_width_px: number`

        The width of the display in pixels.

        minimum: 1

      - `name: "computer"`

        Name of the tool.

        This is how the tool will be called by the model and in `tool_use` blocks.

      - `allowed_callers: optional array of "direct" or "code_execution_20250825" or "code_execution_20260120" or "code_execution_20260521"`

        - `"direct"`

        - `"code_execution_20250825"`

        - `"code_execution_20260120"`

        - `"code_execution_20260521"`

      - `cache_control: optional BetaCacheControlEphemeral or null`

        Create a cache control breakpoint at this content block.

      - `defer_loading: optional boolean`

        If true, tool will not be included in initial system prompt. Only loaded when returned via tool_reference from tool search.

      - `display_number: optional number or null`

        The X11 display number (e.g. 0, 1) for the display.

        minimum: 0

      - `input_examples: optional array of map[unknown]`

      - `strict: optional boolean`

        When true, guarantees schema validation on tool names and inputs

    - `BetaMemoryTool20250818 object`

      - `type: "memory_20250818"`

      - `name: "memory"`

        Name of the tool.

        This is how the tool will be called by the model and in `tool_use` blocks.

      - `allowed_callers: optional array of "direct" or "code_execution_20250825" or "code_execution_20260120" or "code_execution_20260521"`

        - `"direct"`

        - `"code_execution_20250825"`

        - `"code_execution_20260120"`

        - `"code_execution_20260521"`

      - `cache_control: optional BetaCacheControlEphemeral or null`

        Create a cache control breakpoint at this content block.

      - `defer_loading: optional boolean`

        If true, tool will not be included in initial system prompt. Only loaded when returned via tool_reference from tool search.

      - `input_examples: optional array of map[unknown]`

      - `strict: optional boolean`

        When true, guarantees schema validation on tool names and inputs

    - `BetaToolComputerUse20250124 object`

      - `type: "computer_20250124"`

      - `display_height_px: number`

        The height of the display in pixels.

        minimum: 1

      - `display_width_px: number`

        The width of the display in pixels.

        minimum: 1

      - `name: "computer"`

        Name of the tool.

        This is how the tool will be called by the model and in `tool_use` blocks.

      - `allowed_callers: optional array of "direct" or "code_execution_20250825" or "code_execution_20260120" or "code_execution_20260521"`

        - `"direct"`

        - `"code_execution_20250825"`

        - `"code_execution_20260120"`

        - `"code_execution_20260521"`

      - `cache_control: optional BetaCacheControlEphemeral or null`

        Create a cache control breakpoint at this content block.

      - `defer_loading: optional boolean`

        If true, tool will not be included in initial system prompt. Only loaded when returned via tool_reference from tool search.

      - `display_number: optional number or null`

        The X11 display number (e.g. 0, 1) for the display.

        minimum: 0

      - `input_examples: optional array of map[unknown]`

      - `strict: optional boolean`

        When true, guarantees schema validation on tool names and inputs

    - `BetaToolTextEditor20241022 object`

      - `type: "text_editor_20241022"`

      - `name: "str_replace_editor"`

        Name of the tool.

        This is how the tool will be called by the model and in `tool_use` blocks.

      - `allowed_callers: optional array of "direct" or "code_execution_20250825" or "code_execution_20260120" or "code_execution_20260521"`

        - `"direct"`

        - `"code_execution_20250825"`

        - `"code_execution_20260120"`

        - `"code_execution_20260521"`

      - `cache_control: optional BetaCacheControlEphemeral or null`

        Create a cache control breakpoint at this content block.

      - `defer_loading: optional boolean`

        If true, tool will not be included in initial system prompt. Only loaded when returned via tool_reference from tool search.

      - `input_examples: optional array of map[unknown]`

      - `strict: optional boolean`

        When true, guarantees schema validation on tool names and inputs

    - `BetaToolComputerUse20251124 object`

      - `type: "computer_20251124"`

      - `display_height_px: number`

        The height of the display in pixels.

        minimum: 1

      - `display_width_px: number`

        The width of the display in pixels.

        minimum: 1

      - `name: "computer"`

        Name of the tool.

        This is how the tool will be called by the model and in `tool_use` blocks.

      - `allowed_callers: optional array of "direct" or "code_execution_20250825" or "code_execution_20260120" or "code_execution_20260521"`

        - `"direct"`

        - `"code_execution_20250825"`

        - `"code_execution_20260120"`

        - `"code_execution_20260521"`

      - `cache_control: optional BetaCacheControlEphemeral or null`

        Create a cache control breakpoint at this content block.

      - `defer_loading: optional boolean`

        If true, tool will not be included in initial system prompt. Only loaded when returned via tool_reference from tool search.

      - `display_number: optional number or null`

        The X11 display number (e.g. 0, 1) for the display.

        minimum: 0

      - `enable_zoom: optional boolean`

        Whether to enable an action to take a zoomed-in screenshot of the screen.

      - `input_examples: optional array of map[unknown]`

      - `strict: optional boolean`

        When true, guarantees schema validation on tool names and inputs

    - `BetaComputerToolset20260801 object`

      The computer toolset: a single `tools[]` entry (carrying no
      `name`) that declares the computer tool family. The model is
      served the family's tool with any members disabled via `configs`
      removed from its schema. Every member is enabled by default, zoom
      included. The single-tool options `display_number` and
      `enable_zoom` are not fields of a toolset entry — it carries only
      `type`, `configs`, and `cache_control`; zoom is controlled
      via `configs.zoom.enabled`.

      - `type: "computer_toolset_20260801"`

      - `cache_control: optional BetaCacheControlEphemeral or null`

        Create a cache control breakpoint at this content block.

      - `configs: optional BetaComputerToolsetConfigs or null`

        Sparse per-member overrides, keyed by member name. Absent, null, and {} are equivalent; a member's defaults apply wherever its key is absent.

        - `type: optional BetaComputerTypeConfig or null`

          `type`'s config overrides.

          - `defer_loading: optional boolean or null`

            Defer loading for this member. Must resolve to the same value on every enabled member of the toolset.

          - `enabled: optional boolean or null`

            Whether this member is offered to the model. Default is per member, per the toolset's documentation. A member whose enabled resolves false is withheld from the served schema.

        - `cursor_position: optional BetaComputerCursorPositionConfig or null`

          `cursor_position`'s config overrides.

          - `defer_loading: optional boolean or null`

            Defer loading for this member. Must resolve to the same value on every enabled member of the toolset.

          - `enabled: optional boolean or null`

            Whether this member is offered to the model. Default is per member, per the toolset's documentation. A member whose enabled resolves false is withheld from the served schema.

        - `double_click: optional BetaComputerDoubleClickConfig or null`

          `double_click`'s config overrides.

          - `defer_loading: optional boolean or null`

            Defer loading for this member. Must resolve to the same value on every enabled member of the toolset.

          - `enabled: optional boolean or null`

            Whether this member is offered to the model. Default is per member, per the toolset's documentation. A member whose enabled resolves false is withheld from the served schema.

        - `hold_key: optional BetaComputerHoldKeyConfig or null`

          `hold_key`'s config overrides.

          - `defer_loading: optional boolean or null`

            Defer loading for this member. Must resolve to the same value on every enabled member of the toolset.

          - `enabled: optional boolean or null`

            Whether this member is offered to the model. Default is per member, per the toolset's documentation. A member whose enabled resolves false is withheld from the served schema.

        - `key: optional BetaComputerKeyConfig or null`

          `key`'s config overrides.

          - `defer_loading: optional boolean or null`

            Defer loading for this member. Must resolve to the same value on every enabled member of the toolset.

          - `enabled: optional boolean or null`

            Whether this member is offered to the model. Default is per member, per the toolset's documentation. A member whose enabled resolves false is withheld from the served schema.

        - `left_click: optional BetaComputerLeftClickConfig or null`

          `left_click`'s config overrides.

          - `defer_loading: optional boolean or null`

            Defer loading for this member. Must resolve to the same value on every enabled member of the toolset.

          - `enabled: optional boolean or null`

            Whether this member is offered to the model. Default is per member, per the toolset's documentation. A member whose enabled resolves false is withheld from the served schema.

        - `left_click_drag: optional BetaComputerLeftClickDragConfig or null`

          `left_click_drag`'s config overrides.

          - `defer_loading: optional boolean or null`

            Defer loading for this member. Must resolve to the same value on every enabled member of the toolset.

          - `enabled: optional boolean or null`

            Whether this member is offered to the model. Default is per member, per the toolset's documentation. A member whose enabled resolves false is withheld from the served schema.

        - `left_mouse_down: optional BetaComputerLeftMouseDownConfig or null`

          `left_mouse_down`'s config overrides.

          - `defer_loading: optional boolean or null`

            Defer loading for this member. Must resolve to the same value on every enabled member of the toolset.

          - `enabled: optional boolean or null`

            Whether this member is offered to the model. Default is per member, per the toolset's documentation. A member whose enabled resolves false is withheld from the served schema.

        - `left_mouse_up: optional BetaComputerLeftMouseUpConfig or null`

          `left_mouse_up`'s config overrides.

          - `defer_loading: optional boolean or null`

            Defer loading for this member. Must resolve to the same value on every enabled member of the toolset.

          - `enabled: optional boolean or null`

            Whether this member is offered to the model. Default is per member, per the toolset's documentation. A member whose enabled resolves false is withheld from the served schema.

        - `middle_click: optional BetaComputerMiddleClickConfig or null`

          `middle_click`'s config overrides.

          - `defer_loading: optional boolean or null`

            Defer loading for this member. Must resolve to the same value on every enabled member of the toolset.

          - `enabled: optional boolean or null`

            Whether this member is offered to the model. Default is per member, per the toolset's documentation. A member whose enabled resolves false is withheld from the served schema.

        - `mouse_move: optional BetaComputerMouseMoveConfig or null`

          `mouse_move`'s config overrides.

          - `defer_loading: optional boolean or null`

            Defer loading for this member. Must resolve to the same value on every enabled member of the toolset.

          - `enabled: optional boolean or null`

            Whether this member is offered to the model. Default is per member, per the toolset's documentation. A member whose enabled resolves false is withheld from the served schema.

        - `right_click: optional BetaComputerRightClickConfig or null`

          `right_click`'s config overrides.

          - `defer_loading: optional boolean or null`

            Defer loading for this member. Must resolve to the same value on every enabled member of the toolset.

          - `enabled: optional boolean or null`

            Whether this member is offered to the model. Default is per member, per the toolset's documentation. A member whose enabled resolves false is withheld from the served schema.

        - `screenshot: optional BetaComputerScreenshotConfig or null`

          `screenshot`'s config overrides.

          - `defer_loading: optional boolean or null`

            Defer loading for this member. Must resolve to the same value on every enabled member of the toolset.

          - `enabled: optional boolean or null`

            Whether this member is offered to the model. Default is per member, per the toolset's documentation. A member whose enabled resolves false is withheld from the served schema.

        - `scroll: optional BetaComputerScrollConfig or null`

          `scroll`'s config overrides.

          - `defer_loading: optional boolean or null`

            Defer loading for this member. Must resolve to the same value on every enabled member of the toolset.

          - `enabled: optional boolean or null`

            Whether this member is offered to the model. Default is per member, per the toolset's documentation. A member whose enabled resolves false is withheld from the served schema.

        - `triple_click: optional BetaComputerTripleClickConfig or null`

          `triple_click`'s config overrides.

          - `defer_loading: optional boolean or null`

            Defer loading for this member. Must resolve to the same value on every enabled member of the toolset.

          - `enabled: optional boolean or null`

            Whether this member is offered to the model. Default is per member, per the toolset's documentation. A member whose enabled resolves false is withheld from the served schema.

        - `wait: optional BetaComputerWaitConfig or null`

          `wait`'s config overrides.

          - `defer_loading: optional boolean or null`

            Defer loading for this member. Must resolve to the same value on every enabled member of the toolset.

          - `enabled: optional boolean or null`

            Whether this member is offered to the model. Default is per member, per the toolset's documentation. A member whose enabled resolves false is withheld from the served schema.

        - `zoom: optional BetaComputerZoomConfig or null`

          `zoom`'s config overrides.

          - `defer_loading: optional boolean or null`

            Defer loading for this member. Must resolve to the same value on every enabled member of the toolset.

          - `enabled: optional boolean or null`

            Whether this member is offered to the model. Default is per member, per the toolset's documentation. A member whose enabled resolves false is withheld from the served schema.

    - `BetaToolTextEditor20250124 object`

      - `type: "text_editor_20250124"`

      - `name: "str_replace_editor"`

        Name of the tool.

        This is how the tool will be called by the model and in `tool_use` blocks.

      - `allowed_callers: optional array of "direct" or "code_execution_20250825" or "code_execution_20260120" or "code_execution_20260521"`

        - `"direct"`

        - `"code_execution_20250825"`

        - `"code_execution_20260120"`

        - `"code_execution_20260521"`

      - `cache_control: optional BetaCacheControlEphemeral or null`

        Create a cache control breakpoint at this content block.

      - `defer_loading: optional boolean`

        If true, tool will not be included in initial system prompt. Only loaded when returned via tool_reference from tool search.

      - `input_examples: optional array of map[unknown]`

      - `strict: optional boolean`

        When true, guarantees schema validation on tool names and inputs

    - `BetaToolTextEditor20250429 object`

      - `type: "text_editor_20250429"`

      - `name: "str_replace_based_edit_tool"`

        Name of the tool.

        This is how the tool will be called by the model and in `tool_use` blocks.

      - `allowed_callers: optional array of "direct" or "code_execution_20250825" or "code_execution_20260120" or "code_execution_20260521"`

        - `"direct"`

        - `"code_execution_20250825"`

        - `"code_execution_20260120"`

        - `"code_execution_20260521"`

      - `cache_control: optional BetaCacheControlEphemeral or null`

        Create a cache control breakpoint at this content block.

      - `defer_loading: optional boolean`

        If true, tool will not be included in initial system prompt. Only loaded when returned via tool_reference from tool search.

      - `input_examples: optional array of map[unknown]`

      - `strict: optional boolean`

        When true, guarantees schema validation on tool names and inputs

    - `BetaToolTextEditor20250728 object`

      - `type: "text_editor_20250728"`

      - `name: "str_replace_based_edit_tool"`

        Name of the tool.

        This is how the tool will be called by the model and in `tool_use` blocks.

      - `allowed_callers: optional array of "direct" or "code_execution_20250825" or "code_execution_20260120" or "code_execution_20260521"`

        - `"direct"`

        - `"code_execution_20250825"`

        - `"code_execution_20260120"`

        - `"code_execution_20260521"`

      - `cache_control: optional BetaCacheControlEphemeral or null`

        Create a cache control breakpoint at this content block.

      - `defer_loading: optional boolean`

        If true, tool will not be included in initial system prompt. Only loaded when returned via tool_reference from tool search.

      - `input_examples: optional array of map[unknown]`

      - `max_characters: optional number or null`

        Maximum number of characters to display when viewing a file. If not specified, defaults to displaying the full file.

        minimum: 1

      - `strict: optional boolean`

        When true, guarantees schema validation on tool names and inputs

    - `BetaWebSearchTool20250305 object`

      - `type: "web_search_20250305"`

      - `name: "web_search"`

        Name of the tool.

        This is how the tool will be called by the model and in `tool_use` blocks.

      - `allowed_callers: optional array of "direct" or "code_execution_20250825" or "code_execution_20260120" or "code_execution_20260521"`

        - `"direct"`

        - `"code_execution_20250825"`

        - `"code_execution_20260120"`

        - `"code_execution_20260521"`

      - `allowed_domains: optional array of string or null`

        If provided, only these domains will be included in results. Cannot be used alongside `blocked_domains`.

      - `blocked_domains: optional array of string or null`

        If provided, these domains will never appear in results. Cannot be used alongside `allowed_domains`.

      - `cache_control: optional BetaCacheControlEphemeral or null`

        Create a cache control breakpoint at this content block.

      - `defer_loading: optional boolean`

        If true, tool will not be included in initial system prompt. Only loaded when returned via tool_reference from tool search.

      - `max_uses: optional number or null`

        Maximum number of times the tool can be used in the API request.

        minimum: 1

      - `strict: optional boolean`

        When true, guarantees schema validation on tool names and inputs

      - `user_location: optional BetaUserLocation or null`

        Parameters for the user's location. Used to provide more relevant search results.

        - `type: "approximate"`

        - `city: optional string or null`

          The city of the user.

          minLength: 1, maxLength: 255

        - `country: optional string or null`

          The two letter [ISO country code](https://en.wikipedia.org/wiki/ISO_3166-1_alpha-2) of the user.

          minLength: 2, maxLength: 2

        - `region: optional string or null`

          The region of the user.

          minLength: 1, maxLength: 255

        - `timezone: optional string or null`

          The [IANA timezone](https://nodatime.org/TimeZones) of the user.

          minLength: 1, maxLength: 255

    - `BetaWebFetchTool20250910 object`

      - `type: "web_fetch_20250910"`

      - `name: "web_fetch"`

        Name of the tool.

        This is how the tool will be called by the model and in `tool_use` blocks.

      - `allowed_callers: optional array of "direct" or "code_execution_20250825" or "code_execution_20260120" or "code_execution_20260521"`

        - `"direct"`

        - `"code_execution_20250825"`

        - `"code_execution_20260120"`

        - `"code_execution_20260521"`

      - `allowed_domains: optional array of string or null`

        List of domains to allow fetching from

      - `blocked_domains: optional array of string or null`

        List of domains to block fetching from

      - `cache_control: optional BetaCacheControlEphemeral or null`

        Create a cache control breakpoint at this content block.

      - `citations: optional BetaCitationsConfigParam or null`

        Citations configuration for fetched documents. Citations are disabled by default.

        - `enabled: optional boolean`

      - `defer_loading: optional boolean`

        If true, tool will not be included in initial system prompt. Only loaded when returned via tool_reference from tool search.

      - `max_content_tokens: optional number or null`

        Maximum number of tokens used by including web page text content in the context. The limit is approximate and does not apply to binary content such as PDFs.

        minimum: 1

      - `max_uses: optional number or null`

        Maximum number of times the tool can be used in the API request.

        minimum: 1

      - `strict: optional boolean`

        When true, guarantees schema validation on tool names and inputs

      - `url_sources: optional BetaWebFetchURLSources or null`

        Which sources contribute to the set of URLs the tool may fetch. Omitted means every source.

        - `client_tool_results: optional BetaWebFetchURLSourceAll or BetaWebFetchURLSourceNone or BetaWebFetchURLSourceOnly or BetaWebFetchURLSourceExcept`

          Which client tools' results contribute fetchable URLs: "all", "none", or an only or except list of client tool names from tools[].

          - `BetaWebFetchURLSourceAll object`

            The `url_sources` variant under which a source contributes in
            full: every result of the tool filter's source, or all user input.

            - `type: "all"`

          - `BetaWebFetchURLSourceNone object`

            The `url_sources` variant under which a source contributes nothing:
            no result of the tool filter's source, or no user input.

            - `type: "none"`

          - `BetaWebFetchURLSourceOnly object`

            The tool filter variant under which only the named tools' results
            contribute.

            - `type: "only"`

            - `tools: array of BetaWebFetchURLSourceToolReference`

              - `type: "tool_reference"`

              - `name: string`

          - `BetaWebFetchURLSourceExcept object`

            The tool filter variant under which every result but the named
            tools' contributes.

            - `type: "except"`

            - `tools: array of BetaWebFetchURLSourceToolReference`

              - `type: "tool_reference"`

              - `name: string`

        - `server_tool_results: optional BetaWebFetchURLSourceAll or BetaWebFetchURLSourceNone or BetaWebFetchURLSourceOnly or BetaWebFetchURLSourceExcept`

          Which server tools' results contribute fetchable URLs: "all", "none", or an only or except list of server tool names from tools[]; only web_search and web_fetch results ever contribute.

          - `BetaWebFetchURLSourceAll object`

            The `url_sources` variant under which a source contributes in
            full: every result of the tool filter's source, or all user input.

          - `BetaWebFetchURLSourceNone object`

            The `url_sources` variant under which a source contributes nothing:
            no result of the tool filter's source, or no user input.

          - `BetaWebFetchURLSourceOnly object`

            The tool filter variant under which only the named tools' results
            contribute.

          - `BetaWebFetchURLSourceExcept object`

            The tool filter variant under which every result but the named
            tools' contributes.

        - `user_input: optional BetaWebFetchURLSourceAll or BetaWebFetchURLSourceNone`

          Whether URLs in user messages are fetchable: "all" or "none".

          - `BetaWebFetchURLSourceAll object`

            The `url_sources` variant under which a source contributes in
            full: every result of the tool filter's source, or all user input.

          - `BetaWebFetchURLSourceNone object`

            The `url_sources` variant under which a source contributes nothing:
            no result of the tool filter's source, or no user input.

    - `BetaWebSearchTool20260209 object`

      - `type: "web_search_20260209"`

      - `name: "web_search"`

        Name of the tool.

        This is how the tool will be called by the model and in `tool_use` blocks.

      - `allowed_callers: optional array of "direct" or "code_execution_20250825" or "code_execution_20260120" or "code_execution_20260521"`

        - `"direct"`

        - `"code_execution_20250825"`

        - `"code_execution_20260120"`

        - `"code_execution_20260521"`

      - `allowed_domains: optional array of string or null`

        If provided, only these domains will be included in results. Cannot be used alongside `blocked_domains`.

      - `blocked_domains: optional array of string or null`

        If provided, these domains will never appear in results. Cannot be used alongside `allowed_domains`.

      - `cache_control: optional BetaCacheControlEphemeral or null`

        Create a cache control breakpoint at this content block.

      - `defer_loading: optional boolean`

        If true, tool will not be included in initial system prompt. Only loaded when returned via tool_reference from tool search.

      - `max_uses: optional number or null`

        Maximum number of times the tool can be used in the API request.

        minimum: 1

      - `strict: optional boolean`

        When true, guarantees schema validation on tool names and inputs

      - `user_location: optional BetaUserLocation or null`

        Parameters for the user's location. Used to provide more relevant search results.

    - `BetaWebFetchTool20260209 object`

      - `type: "web_fetch_20260209"`

      - `name: "web_fetch"`

        Name of the tool.

        This is how the tool will be called by the model and in `tool_use` blocks.

      - `allowed_callers: optional array of "direct" or "code_execution_20250825" or "code_execution_20260120" or "code_execution_20260521"`

        - `"direct"`

        - `"code_execution_20250825"`

        - `"code_execution_20260120"`

        - `"code_execution_20260521"`

      - `allowed_domains: optional array of string or null`

        List of domains to allow fetching from

      - `blocked_domains: optional array of string or null`

        List of domains to block fetching from

      - `cache_control: optional BetaCacheControlEphemeral or null`

        Create a cache control breakpoint at this content block.

      - `citations: optional BetaCitationsConfigParam or null`

        Citations configuration for fetched documents. Citations are disabled by default.

      - `defer_loading: optional boolean`

        If true, tool will not be included in initial system prompt. Only loaded when returned via tool_reference from tool search.

      - `max_content_tokens: optional number or null`

        Maximum number of tokens used by including web page text content in the context. The limit is approximate and does not apply to binary content such as PDFs.

        minimum: 1

      - `max_uses: optional number or null`

        Maximum number of times the tool can be used in the API request.

        minimum: 1

      - `strict: optional boolean`

        When true, guarantees schema validation on tool names and inputs

      - `url_sources: optional BetaWebFetchURLSources or null`

        Which sources contribute to the set of URLs the tool may fetch. Omitted means every source.

    - `BetaWebFetchTool20260309 object`

      Web fetch tool with use_cache parameter for bypassing cached content.

      - `type: "web_fetch_20260309"`

      - `name: "web_fetch"`

        Name of the tool.

        This is how the tool will be called by the model and in `tool_use` blocks.

      - `allowed_callers: optional array of "direct" or "code_execution_20250825" or "code_execution_20260120" or "code_execution_20260521"`

        - `"direct"`

        - `"code_execution_20250825"`

        - `"code_execution_20260120"`

        - `"code_execution_20260521"`

      - `allowed_domains: optional array of string or null`

        List of domains to allow fetching from

      - `blocked_domains: optional array of string or null`

        List of domains to block fetching from

      - `cache_control: optional BetaCacheControlEphemeral or null`

        Create a cache control breakpoint at this content block.

      - `citations: optional BetaCitationsConfigParam or null`

        Citations configuration for fetched documents. Citations are disabled by default.

      - `defer_loading: optional boolean`

        If true, tool will not be included in initial system prompt. Only loaded when returned via tool_reference from tool search.

      - `max_content_tokens: optional number or null`

        Maximum number of tokens used by including web page text content in the context. The limit is approximate and does not apply to binary content such as PDFs.

        minimum: 1

      - `max_uses: optional number or null`

        Maximum number of times the tool can be used in the API request.

        minimum: 1

      - `strict: optional boolean`

        When true, guarantees schema validation on tool names and inputs

      - `url_sources: optional BetaWebFetchURLSources or null`

        Which sources contribute to the set of URLs the tool may fetch. Omitted means every source.

      - `use_cache: optional boolean`

        Whether to use cached content. Set to false to bypass the cache and fetch fresh content. Only set to false when the user explicitly requests fresh content or when fetching rapidly-changing sources.

    - `BetaWebSearchTool20260318 object`

      - `type: "web_search_20260318"`

      - `name: "web_search"`

        Name of the tool.

        This is how the tool will be called by the model and in `tool_use` blocks.

      - `allowed_callers: optional array of "direct" or "code_execution_20250825" or "code_execution_20260120" or "code_execution_20260521"`

        - `"direct"`

        - `"code_execution_20250825"`

        - `"code_execution_20260120"`

        - `"code_execution_20260521"`

      - `allowed_domains: optional array of string or null`

        If provided, only these domains will be included in results. Cannot be used alongside `blocked_domains`.

      - `blocked_domains: optional array of string or null`

        If provided, these domains will never appear in results. Cannot be used alongside `allowed_domains`.

      - `cache_control: optional BetaCacheControlEphemeral or null`

        Create a cache control breakpoint at this content block.

      - `defer_loading: optional boolean`

        If true, tool will not be included in initial system prompt. Only loaded when returned via tool_reference from tool search.

      - `max_uses: optional number or null`

        Maximum number of times the tool can be used in the API request.

        minimum: 1

      - `response_inclusion: optional "full" or "excluded"`

        How this tool's result blocks appear in the API response when the result was consumed by a completed code_execution call in the same turn. 'full' returns the complete content (default). 'excluded' drops the nested server_tool_use and result block pair entirely. Results from direct calls, or from code_execution calls that paused before completing, are always returned in full so they can be sent back on the next turn.

        - `"full"`

        - `"excluded"`

      - `strict: optional boolean`

        When true, guarantees schema validation on tool names and inputs

      - `user_location: optional BetaUserLocation or null`

        Parameters for the user's location. Used to provide more relevant search results.

    - `BetaWebFetchTool20260318 object`

      - `type: "web_fetch_20260318"`

      - `name: "web_fetch"`

        Name of the tool.

        This is how the tool will be called by the model and in `tool_use` blocks.

      - `allowed_callers: optional array of "direct" or "code_execution_20250825" or "code_execution_20260120" or "code_execution_20260521"`

        - `"direct"`

        - `"code_execution_20250825"`

        - `"code_execution_20260120"`

        - `"code_execution_20260521"`

      - `allowed_domains: optional array of string or null`

        List of domains to allow fetching from

      - `blocked_domains: optional array of string or null`

        List of domains to block fetching from

      - `cache_control: optional BetaCacheControlEphemeral or null`

        Create a cache control breakpoint at this content block.

      - `citations: optional BetaCitationsConfigParam or null`

        Citations configuration for fetched documents. Citations are disabled by default.

      - `defer_loading: optional boolean`

        If true, tool will not be included in initial system prompt. Only loaded when returned via tool_reference from tool search.

      - `max_content_tokens: optional number or null`

        Maximum number of tokens used by including web page text content in the context. The limit is approximate and does not apply to binary content such as PDFs.

        minimum: 1

      - `max_uses: optional number or null`

        Maximum number of times the tool can be used in the API request.

        minimum: 1

      - `response_inclusion: optional "full" or "excluded"`

        How this tool's result blocks appear in the API response when the result was consumed by a completed code_execution call in the same turn. 'full' returns the complete content (default). 'excluded' drops the nested server_tool_use and result block pair entirely. Results from direct calls, or from code_execution calls that paused before completing, are always returned in full so they can be sent back on the next turn.

        - `"full"`

        - `"excluded"`

      - `strict: optional boolean`

        When true, guarantees schema validation on tool names and inputs

      - `url_sources: optional BetaWebFetchURLSources or null`

        Which sources contribute to the set of URLs the tool may fetch. Omitted means every source.

      - `use_cache: optional boolean`

        Whether to use cached content. Set to false to bypass the cache and fetch fresh content. Only set to false when the user explicitly requests fresh content or when fetching rapidly-changing sources.

    - `BetaAdvisorTool20260301 object`

      - `type: "advisor_20260301"`

      - `model: Model`

        The model that will complete your prompt.

        See [models](https://docs.anthropic.com/en/docs/models-overview) for additional details and options.

        - `"claude-opus-5-6"`

          Powerful intelligence for coding, knowledge work, and long-running agents

        - `"claude-sonnet-5-6"`

          Efficient model for coding and agents

        - `"claude-fable-5-2"`

          Built for the most ambitious work in coding, enterprise workflows, and the sciences

        - `"claude-mythos-5-2"`

          Built for the most demanding cybersecurity and life sciences research, available through verification programs

        - `"claude-haiku-5-5"`

          Fastest model for high-volume, real-time tasks

        - `"claude-sonnet-5-5"`

          Efficient model for coding and agents

        - `"claude-fable-5-1"`

          Frontier intelligence for ambitious tasks across coding, scientific discovery, and enterprise workflows

        - `"claude-opus-5-5"`

          Powerful intelligence for coding, knowledge work, and long-running agents

        - `"claude-mythos-5-1"`

          Our most capable model for cybersecurity and biology research, available through trusted access programs

        - `"claude-sonnet-5"`

          Efficient model for coding and agents

        - `"claude-fable-5"`

          Next generation of intelligence for the hardest knowledge work and coding problems

        - `"claude-mythos-5"`

          Most capable model for cybersecurity and biology research

        - `"claude-opus-5"`

          Powerful intelligence for long-running agents and coding

        - `"claude-opus-4-8"`

          Powerful intelligence for long-running agents and coding

        - `"claude-opus-4-7"`

          Powerful intelligence for long-running agents and coding

        - `"claude-opus-4-6"`

          Powerful intelligence for long-running agents and coding

        - `"claude-sonnet-4-6"`

          Best combination of speed and intelligence

        - `"claude-haiku-4-5"`

        - `"claude-haiku-4-5-20251001"`

        - `"claude-opus-4-5"`

          **Deprecated**: Will reach end-of-life on January 22, 2027. Please migrate to claude-opus-5-5. Visit https://docs.anthropic.com/en/docs/resources/model-deprecations for more information.

          Powerful intelligence for long-running agents and coding

        - `"claude-opus-4-5-20251101"`

          **Deprecated**: Will reach end-of-life on January 22, 2027. Please migrate to claude-opus-5-5. Visit https://docs.anthropic.com/en/docs/resources/model-deprecations for more information.

          Powerful intelligence for long-running agents and coding

        - `string`

      - `name: "advisor"`

        Name of the tool.

        This is how the tool will be called by the model and in `tool_use` blocks.

      - `allowed_callers: optional array of "direct" or "code_execution_20250825" or "code_execution_20260120" or "code_execution_20260521"`

        - `"direct"`

        - `"code_execution_20250825"`

        - `"code_execution_20260120"`

        - `"code_execution_20260521"`

      - `cache_control: optional BetaCacheControlEphemeral or null`

        Create a cache control breakpoint at this content block.

      - `caching: optional BetaCacheControlEphemeral or null`

        Caching for the advisor's own prompt. When set, each advisor call writes a cache entry at the given TTL so subsequent calls in the same conversation read the stable prefix. When omitted, the advisor prompt is not cached.

      - `defer_loading: optional boolean`

        If true, tool will not be included in initial system prompt. Only loaded when returned via tool_reference from tool search.

      - `max_tokens: optional number or null`

        Bounds the advisor's total output (thinking + text) per call. When the advisor hits this cap, the returned advisor_result or advisor_redacted_result block carries stop_reason='max_tokens', and a truncation note is appended to the advice text the worker model sees (inside the encrypted blob in redacted mode). When set, the API also passes the advisor its remaining-token budget, so the advisor shapes its output toward the cap. When omitted, the advisor model's default output cap applies and the API doesn't pass a budget.

        minimum: 1024

      - `max_uses: optional number or null`

        Maximum number of times the tool can be used in the API request.

        minimum: 1

      - `strict: optional boolean`

        When true, guarantees schema validation on tool names and inputs

    - `BetaToolSearchToolBM25_20251119 object`

      - `type: "tool_search_tool_bm25_20251119" or "tool_search_tool_bm25"`

        - `"tool_search_tool_bm25_20251119"`

        - `"tool_search_tool_bm25"`

      - `name: "tool_search_tool_bm25"`

        Name of the tool.

        This is how the tool will be called by the model and in `tool_use` blocks.

      - `allowed_callers: optional array of "direct" or "code_execution_20250825" or "code_execution_20260120" or "code_execution_20260521"`

        - `"direct"`

        - `"code_execution_20250825"`

        - `"code_execution_20260120"`

        - `"code_execution_20260521"`

      - `cache_control: optional BetaCacheControlEphemeral or null`

        Create a cache control breakpoint at this content block.

      - `defer_loading: optional boolean`

        If true, tool will not be included in initial system prompt. Only loaded when returned via tool_reference from tool search.

      - `strict: optional boolean`

        When true, guarantees schema validation on tool names and inputs

    - `BetaToolSearchToolRegex20251119 object`

      - `type: "tool_search_tool_regex_20251119" or "tool_search_tool_regex"`

        - `"tool_search_tool_regex_20251119"`

        - `"tool_search_tool_regex"`

      - `name: "tool_search_tool_regex"`

        Name of the tool.

        This is how the tool will be called by the model and in `tool_use` blocks.

      - `allowed_callers: optional array of "direct" or "code_execution_20250825" or "code_execution_20260120" or "code_execution_20260521"`

        - `"direct"`

        - `"code_execution_20250825"`

        - `"code_execution_20260120"`

        - `"code_execution_20260521"`

      - `cache_control: optional BetaCacheControlEphemeral or null`

        Create a cache control breakpoint at this content block.

      - `defer_loading: optional boolean`

        If true, tool will not be included in initial system prompt. Only loaded when returned via tool_reference from tool search.

      - `strict: optional boolean`

        When true, guarantees schema validation on tool names and inputs

    - `BetaMCPToolset object`

      Configuration for a group of tools from an MCP server.

      Allows configuring enabled status and defer_loading for all tools
      from an MCP server, with optional per-tool overrides.

      - `type: "mcp_toolset"`

      - `mcp_server_name: string`

        Name of the MCP server to configure tools for

        minLength: 1, maxLength: 255

      - `cache_control: optional BetaCacheControlEphemeral or null`

        Create a cache control breakpoint at this content block.

      - `configs: optional map[BetaMCPToolConfig] or null`

        Configuration overrides for specific tools, keyed by tool name

        - `defer_loading: optional boolean`

        - `enabled: optional boolean`

      - `default_config: optional BetaMCPToolDefaultConfig`

        Default configuration applied to all tools from this server

        - `defer_loading: optional boolean`

        - `enabled: optional boolean`

      - `tools: optional array of BetaMCPToolParam or null`

        The server's tool listing, pinned: when present, the server is not asked for its tools before sampling and exactly these entries, with `default_config` and `configs` applied, are the toolset's tools. Copy it from the `mcp_tool_listing` block of an earlier response.

        - `input_schema: map[unknown]`

          The tool's input schema as the MCP server lists it, verbatim.

        - `name: string`

          The tool's name as the MCP server lists it (not prefixed with the server name).

          minLength: 1

        - `description: optional string or null`

          The tool's description as the MCP server lists it.

    - `BetaWaitTool20261101 object`

      The tool that the model calls when it has nothing to do until a running
      tool call has a result.

      Declare it from the first request of a conversation, so that `tools` does not
      change midway. A request must declare it once `messages` holds a `tool_result`
      whose `status` is `running`, or a later result for the same call.

      The API does not wait. After a `wait` call, send your next request when a
      result is ready, or when any `timeout_seconds` in the `wait` call's input or
      your `max_wait_seconds` has passed. In that request, answer the `wait` call
      with a `tool_result` of its own, and send each ready result as a `tool_result`
      with the `tool_use_id` of the call that it belongs to.

      - `type: "wait_20261101"`

      - `name: "wait"`

        Name of the tool.

        This is how the tool will be called by the model and in `tool_use` blocks.

      - `cache_control: optional BetaCacheControlEphemeral or null`

        Create a cache control breakpoint at this content block.

      - `max_wait_seconds: optional number`

        The longest that one wait may last, in seconds. The model is told this limit. The API does not enforce it, so your code must end the wait.

        minimum: 1, maximum: 86400

### Beta Tool Change Tool Definition Param

- `BetaToolChangeToolDefinitionParam object`

  A tool defined by value: `definition` is a `tools` entry (any kind
  `tools` accepts, an MCP toolset included). An `mcp_toolset` given here
  also requires `mcp-client-2026-09-15` or a later MCP beta.

  - `type: "tool_definition"`

  - `definition: BetaToolUnion`

    - `BetaTool object`

      - `type: optional "custom" or null`

      - `input_schema: object`

        [JSON schema](https://json-schema.org/draft/2020-12) for this tool's input.

        This defines the shape of the `input` that your tool accepts and that the model will produce.

        - `type: "object"`

        - `properties: optional map[unknown] or null`

        - `required: optional array of string or null`

      - `name: string`

        Name of the tool.

        This is how the tool will be called by the model and in `tool_use` blocks.

        minLength: 1, maxLength: 128, pattern: ^[a-zA-Z0-9_-]{1,128}$

      - `allowed_callers: optional array of "direct" or "code_execution_20250825" or "code_execution_20260120" or "code_execution_20260521"`

        - `"direct"`

        - `"code_execution_20250825"`

        - `"code_execution_20260120"`

        - `"code_execution_20260521"`

      - `cache_control: optional BetaCacheControlEphemeral or null`

        Create a cache control breakpoint at this content block.

        - `type: "ephemeral"`

        - `ttl: optional "5m" or "1h"`

          The time-to-live for the cache control breakpoint.

          This may be one the following values:

          - `5m`: 5 minutes
          - `1h`: 1 hour

          Defaults to `5m`. See [prompt caching pricing](https://platform.claude.com/docs/en/build-with-claude/prompt-caching?sdk=http) for details.

          - `"5m"`

          - `"1h"`

      - `defer_loading: optional boolean`

        If true, tool will not be included in initial system prompt. Only loaded when returned via tool_reference from tool search.

      - `description: optional string`

        Description of what this tool does.

        Tool descriptions should be as detailed as possible. The more information that the model has about what the tool is and how to use it, the better it will perform. You can use natural language descriptions to reinforce important aspects of the tool input JSON schema.

      - `eager_input_streaming: optional boolean or null`

        Enable eager input streaming for this tool. When true, tool input parameters will be streamed incrementally as they are generated, and types will be inferred on-the-fly rather than buffering the full JSON output. When false, streaming is disabled for this tool even if the fine-grained-tool-streaming beta is active. When null (default), uses the default behavior based on beta headers.

      - `input_examples: optional array of map[unknown]`

      - `strict: optional boolean`

        When true, guarantees schema validation on tool names and inputs

    - `BetaToolBash20241022 object`

      - `type: "bash_20241022"`

      - `name: "bash"`

        Name of the tool.

        This is how the tool will be called by the model and in `tool_use` blocks.

      - `allowed_callers: optional array of "direct" or "code_execution_20250825" or "code_execution_20260120" or "code_execution_20260521"`

        - `"direct"`

        - `"code_execution_20250825"`

        - `"code_execution_20260120"`

        - `"code_execution_20260521"`

      - `cache_control: optional BetaCacheControlEphemeral or null`

        Create a cache control breakpoint at this content block.

      - `defer_loading: optional boolean`

        If true, tool will not be included in initial system prompt. Only loaded when returned via tool_reference from tool search.

      - `input_examples: optional array of map[unknown]`

      - `strict: optional boolean`

        When true, guarantees schema validation on tool names and inputs

    - `BetaToolBash20250124 object`

      - `type: "bash_20250124"`

      - `name: "bash"`

        Name of the tool.

        This is how the tool will be called by the model and in `tool_use` blocks.

      - `allowed_callers: optional array of "direct" or "code_execution_20250825" or "code_execution_20260120" or "code_execution_20260521"`

        - `"direct"`

        - `"code_execution_20250825"`

        - `"code_execution_20260120"`

        - `"code_execution_20260521"`

      - `cache_control: optional BetaCacheControlEphemeral or null`

        Create a cache control breakpoint at this content block.

      - `defer_loading: optional boolean`

        If true, tool will not be included in initial system prompt. Only loaded when returned via tool_reference from tool search.

      - `input_examples: optional array of map[unknown]`

      - `strict: optional boolean`

        When true, guarantees schema validation on tool names and inputs

    - `BetaCodeExecutionTool20250522 object`

      - `type: "code_execution_20250522"`

      - `name: "code_execution"`

        Name of the tool.

        This is how the tool will be called by the model and in `tool_use` blocks.

      - `allowed_callers: optional array of "direct" or "code_execution_20250825" or "code_execution_20260120" or "code_execution_20260521"`

        - `"direct"`

        - `"code_execution_20250825"`

        - `"code_execution_20260120"`

        - `"code_execution_20260521"`

      - `cache_control: optional BetaCacheControlEphemeral or null`

        Create a cache control breakpoint at this content block.

      - `defer_loading: optional boolean`

        If true, tool will not be included in initial system prompt. Only loaded when returned via tool_reference from tool search.

      - `strict: optional boolean`

        When true, guarantees schema validation on tool names and inputs

    - `BetaCodeExecutionTool20250825 object`

      - `type: "code_execution_20250825"`

      - `name: "code_execution"`

        Name of the tool.

        This is how the tool will be called by the model and in `tool_use` blocks.

      - `allowed_callers: optional array of "direct" or "code_execution_20250825" or "code_execution_20260120" or "code_execution_20260521"`

        - `"direct"`

        - `"code_execution_20250825"`

        - `"code_execution_20260120"`

        - `"code_execution_20260521"`

      - `cache_control: optional BetaCacheControlEphemeral or null`

        Create a cache control breakpoint at this content block.

      - `defer_loading: optional boolean`

        If true, tool will not be included in initial system prompt. Only loaded when returned via tool_reference from tool search.

      - `strict: optional boolean`

        When true, guarantees schema validation on tool names and inputs

    - `BetaCodeExecutionTool20260120 object`

      A `tools` entry for the code execution tool, version `code_execution_20260120`. It adds REPL state persistence to version `code_execution_20250825`.

      REPL state persistence applies with programmatic tool calling. With it, the Python interpreter state, such as variable bindings, persists across requests that reuse the container.

      See the [code execution tool guide](https://platform.claude.com/docs/en/agents-and-tools/tool-use/code-execution-tool?sdk=http#tool-versions) to learn what each tool version adds.

      - `type: "code_execution_20260120"`

      - `name: "code_execution"`

        Name of the tool.

        This is how the tool will be called by the model and in `tool_use` blocks.

      - `allowed_callers: optional array of "direct" or "code_execution_20250825" or "code_execution_20260120" or "code_execution_20260521"`

        - `"direct"`

        - `"code_execution_20250825"`

        - `"code_execution_20260120"`

        - `"code_execution_20260521"`

      - `cache_control: optional BetaCacheControlEphemeral or null`

        Create a cache control breakpoint at this content block.

      - `defer_loading: optional boolean`

        If true, tool will not be included in initial system prompt. Only loaded when returned via tool_reference from tool search.

      - `strict: optional boolean`

        When true, guarantees schema validation on tool names and inputs

    - `BetaCodeExecutionTool20260521 object`

      Code execution tool with REPL state persistence.

      - `type: "code_execution_20260521"`

      - `name: "code_execution"`

        Name of the tool.

        This is how the tool will be called by the model and in `tool_use` blocks.

      - `allowed_callers: optional array of "direct" or "code_execution_20250825" or "code_execution_20260120" or "code_execution_20260521"`

        - `"direct"`

        - `"code_execution_20250825"`

        - `"code_execution_20260120"`

        - `"code_execution_20260521"`

      - `cache_control: optional BetaCacheControlEphemeral or null`

        Create a cache control breakpoint at this content block.

      - `defer_loading: optional boolean`

        If true, tool will not be included in initial system prompt. Only loaded when returned via tool_reference from tool search.

      - `strict: optional boolean`

        When true, guarantees schema validation on tool names and inputs

    - `BetaBrowserToolset20260801 object`

      The browser toolset: a single `tools[]` entry (carrying no
      `name`) that declares the browser tool family. The model is served
      the family's tool with any members disabled via `configs` removed
      from its schema.

      - `type: "browser_toolset_20260801"`

      - `cache_control: optional BetaCacheControlEphemeral or null`

        Create a cache control breakpoint at this content block.

      - `configs: optional BetaBrowserToolsetConfigs or null`

        Sparse per-member overrides, keyed by member name. Absent, null, and {} are equivalent; a member's defaults apply wherever its key is absent.

        - `type: optional BetaBrowserTypeConfig or null`

          `type`'s config overrides.

          - `defer_loading: optional boolean or null`

            Defer loading for this member. Must resolve to the same value on every enabled member of the toolset.

          - `enabled: optional boolean or null`

            Whether this member is offered to the model. Default is per member, per the toolset's documentation. A member whose enabled resolves false is withheld from the served schema.

        - `close_tab: optional BetaBrowserCloseTabConfig or null`

          `close_tab`'s config overrides.

          - `defer_loading: optional boolean or null`

            Defer loading for this member. Must resolve to the same value on every enabled member of the toolset.

          - `enabled: optional boolean or null`

            Whether this member is offered to the model. Default is per member, per the toolset's documentation. A member whose enabled resolves false is withheld from the served schema.

        - `double_click: optional BetaBrowserDoubleClickConfig or null`

          `double_click`'s config overrides.

          - `defer_loading: optional boolean or null`

            Defer loading for this member. Must resolve to the same value on every enabled member of the toolset.

          - `enabled: optional boolean or null`

            Whether this member is offered to the model. Default is per member, per the toolset's documentation. A member whose enabled resolves false is withheld from the served schema.

        - `file_upload: optional BetaBrowserFileUploadConfig or null`

          `file_upload`'s config overrides.

          - `defer_loading: optional boolean or null`

            Defer loading for this member. Must resolve to the same value on every enabled member of the toolset.

          - `enabled: optional boolean or null`

            Whether this member is offered to the model. Default is per member, per the toolset's documentation. A member whose enabled resolves false is withheld from the served schema.

        - `find: optional BetaBrowserFindConfig or null`

          `find`'s config overrides.

          - `defer_loading: optional boolean or null`

            Defer loading for this member. Must resolve to the same value on every enabled member of the toolset.

          - `enabled: optional boolean or null`

            Whether this member is offered to the model. Default is per member, per the toolset's documentation. A member whose enabled resolves false is withheld from the served schema.

        - `form_input: optional BetaBrowserFormInputConfig or null`

          `form_input`'s config overrides.

          - `defer_loading: optional boolean or null`

            Defer loading for this member. Must resolve to the same value on every enabled member of the toolset.

          - `enabled: optional boolean or null`

            Whether this member is offered to the model. Default is per member, per the toolset's documentation. A member whose enabled resolves false is withheld from the served schema.

        - `get_page_text: optional BetaBrowserGetPageTextConfig or null`

          `get_page_text`'s config overrides.

          - `defer_loading: optional boolean or null`

            Defer loading for this member. Must resolve to the same value on every enabled member of the toolset.

          - `enabled: optional boolean or null`

            Whether this member is offered to the model. Default is per member, per the toolset's documentation. A member whose enabled resolves false is withheld from the served schema.

        - `hold_key: optional BetaBrowserHoldKeyConfig or null`

          `hold_key`'s config overrides.

          - `defer_loading: optional boolean or null`

            Defer loading for this member. Must resolve to the same value on every enabled member of the toolset.

          - `enabled: optional boolean or null`

            Whether this member is offered to the model. Default is per member, per the toolset's documentation. A member whose enabled resolves false is withheld from the served schema.

        - `hover: optional BetaBrowserHoverConfig or null`

          `hover`'s config overrides.

          - `defer_loading: optional boolean or null`

            Defer loading for this member. Must resolve to the same value on every enabled member of the toolset.

          - `enabled: optional boolean or null`

            Whether this member is offered to the model. Default is per member, per the toolset's documentation. A member whose enabled resolves false is withheld from the served schema.

        - `javascript_exec: optional BetaBrowserJavaScriptExecConfig or null`

          `javascript_exec`'s config overrides.

          - `defer_loading: optional boolean or null`

            Defer loading for this member. Must resolve to the same value on every enabled member of the toolset.

          - `enabled: optional boolean or null`

            Whether this member is offered to the model. Default is per member, per the toolset's documentation. A member whose enabled resolves false is withheld from the served schema.

        - `key: optional BetaBrowserKeyConfig or null`

          `key`'s config overrides.

          - `defer_loading: optional boolean or null`

            Defer loading for this member. Must resolve to the same value on every enabled member of the toolset.

          - `enabled: optional boolean or null`

            Whether this member is offered to the model. Default is per member, per the toolset's documentation. A member whose enabled resolves false is withheld from the served schema.

        - `left_click: optional BetaBrowserLeftClickConfig or null`

          `left_click`'s config overrides.

          - `defer_loading: optional boolean or null`

            Defer loading for this member. Must resolve to the same value on every enabled member of the toolset.

          - `enabled: optional boolean or null`

            Whether this member is offered to the model. Default is per member, per the toolset's documentation. A member whose enabled resolves false is withheld from the served schema.

        - `left_click_drag: optional BetaBrowserLeftClickDragConfig or null`

          `left_click_drag`'s config overrides.

          - `defer_loading: optional boolean or null`

            Defer loading for this member. Must resolve to the same value on every enabled member of the toolset.

          - `enabled: optional boolean or null`

            Whether this member is offered to the model. Default is per member, per the toolset's documentation. A member whose enabled resolves false is withheld from the served schema.

        - `left_mouse_down: optional BetaBrowserLeftMouseDownConfig or null`

          `left_mouse_down`'s config overrides.

          - `defer_loading: optional boolean or null`

            Defer loading for this member. Must resolve to the same value on every enabled member of the toolset.

          - `enabled: optional boolean or null`

            Whether this member is offered to the model. Default is per member, per the toolset's documentation. A member whose enabled resolves false is withheld from the served schema.

        - `left_mouse_up: optional BetaBrowserLeftMouseUpConfig or null`

          `left_mouse_up`'s config overrides.

          - `defer_loading: optional boolean or null`

            Defer loading for this member. Must resolve to the same value on every enabled member of the toolset.

          - `enabled: optional boolean or null`

            Whether this member is offered to the model. Default is per member, per the toolset's documentation. A member whose enabled resolves false is withheld from the served schema.

        - `list_tabs: optional BetaBrowserListTabsConfig or null`

          `list_tabs`'s config overrides.

          - `defer_loading: optional boolean or null`

            Defer loading for this member. Must resolve to the same value on every enabled member of the toolset.

          - `enabled: optional boolean or null`

            Whether this member is offered to the model. Default is per member, per the toolset's documentation. A member whose enabled resolves false is withheld from the served schema.

        - `middle_click: optional BetaBrowserMiddleClickConfig or null`

          `middle_click`'s config overrides.

          - `defer_loading: optional boolean or null`

            Defer loading for this member. Must resolve to the same value on every enabled member of the toolset.

          - `enabled: optional boolean or null`

            Whether this member is offered to the model. Default is per member, per the toolset's documentation. A member whose enabled resolves false is withheld from the served schema.

        - `mouse_move: optional BetaBrowserMouseMoveConfig or null`

          `mouse_move`'s config overrides.

          - `defer_loading: optional boolean or null`

            Defer loading for this member. Must resolve to the same value on every enabled member of the toolset.

          - `enabled: optional boolean or null`

            Whether this member is offered to the model. Default is per member, per the toolset's documentation. A member whose enabled resolves false is withheld from the served schema.

        - `navigate: optional BetaBrowserNavigateConfig or null`

          `navigate`'s config overrides.

          - `defer_loading: optional boolean or null`

            Defer loading for this member. Must resolve to the same value on every enabled member of the toolset.

          - `enabled: optional boolean or null`

            Whether this member is offered to the model. Default is per member, per the toolset's documentation. A member whose enabled resolves false is withheld from the served schema.

        - `new_tab: optional BetaBrowserNewTabConfig or null`

          `new_tab`'s config overrides.

          - `defer_loading: optional boolean or null`

            Defer loading for this member. Must resolve to the same value on every enabled member of the toolset.

          - `enabled: optional boolean or null`

            Whether this member is offered to the model. Default is per member, per the toolset's documentation. A member whose enabled resolves false is withheld from the served schema.

        - `read_console: optional BetaBrowserReadConsoleConfig or null`

          `read_console`'s config overrides.

          - `defer_loading: optional boolean or null`

            Defer loading for this member. Must resolve to the same value on every enabled member of the toolset.

          - `enabled: optional boolean or null`

            Whether this member is offered to the model. Default is per member, per the toolset's documentation. A member whose enabled resolves false is withheld from the served schema.

        - `read_network: optional BetaBrowserReadNetworkConfig or null`

          `read_network`'s config overrides.

          - `defer_loading: optional boolean or null`

            Defer loading for this member. Must resolve to the same value on every enabled member of the toolset.

          - `enabled: optional boolean or null`

            Whether this member is offered to the model. Default is per member, per the toolset's documentation. A member whose enabled resolves false is withheld from the served schema.

        - `read_page: optional BetaBrowserReadPageConfig or null`

          `read_page`'s config overrides.

          - `defer_loading: optional boolean or null`

            Defer loading for this member. Must resolve to the same value on every enabled member of the toolset.

          - `enabled: optional boolean or null`

            Whether this member is offered to the model. Default is per member, per the toolset's documentation. A member whose enabled resolves false is withheld from the served schema.

        - `right_click: optional BetaBrowserRightClickConfig or null`

          `right_click`'s config overrides.

          - `defer_loading: optional boolean or null`

            Defer loading for this member. Must resolve to the same value on every enabled member of the toolset.

          - `enabled: optional boolean or null`

            Whether this member is offered to the model. Default is per member, per the toolset's documentation. A member whose enabled resolves false is withheld from the served schema.

        - `screenshot: optional BetaBrowserScreenshotConfig or null`

          `screenshot`'s config overrides.

          - `defer_loading: optional boolean or null`

            Defer loading for this member. Must resolve to the same value on every enabled member of the toolset.

          - `enabled: optional boolean or null`

            Whether this member is offered to the model. Default is per member, per the toolset's documentation. A member whose enabled resolves false is withheld from the served schema.

        - `scroll: optional BetaBrowserScrollConfig or null`

          `scroll`'s config overrides.

          - `defer_loading: optional boolean or null`

            Defer loading for this member. Must resolve to the same value on every enabled member of the toolset.

          - `enabled: optional boolean or null`

            Whether this member is offered to the model. Default is per member, per the toolset's documentation. A member whose enabled resolves false is withheld from the served schema.

        - `scroll_to: optional BetaBrowserScrollToConfig or null`

          `scroll_to`'s config overrides.

          - `defer_loading: optional boolean or null`

            Defer loading for this member. Must resolve to the same value on every enabled member of the toolset.

          - `enabled: optional boolean or null`

            Whether this member is offered to the model. Default is per member, per the toolset's documentation. A member whose enabled resolves false is withheld from the served schema.

        - `switch_tab: optional BetaBrowserSwitchTabConfig or null`

          `switch_tab`'s config overrides.

          - `defer_loading: optional boolean or null`

            Defer loading for this member. Must resolve to the same value on every enabled member of the toolset.

          - `enabled: optional boolean or null`

            Whether this member is offered to the model. Default is per member, per the toolset's documentation. A member whose enabled resolves false is withheld from the served schema.

        - `triple_click: optional BetaBrowserTripleClickConfig or null`

          `triple_click`'s config overrides.

          - `defer_loading: optional boolean or null`

            Defer loading for this member. Must resolve to the same value on every enabled member of the toolset.

          - `enabled: optional boolean or null`

            Whether this member is offered to the model. Default is per member, per the toolset's documentation. A member whose enabled resolves false is withheld from the served schema.

        - `wait: optional BetaBrowserWaitConfig or null`

          `wait`'s config overrides.

          - `defer_loading: optional boolean or null`

            Defer loading for this member. Must resolve to the same value on every enabled member of the toolset.

          - `enabled: optional boolean or null`

            Whether this member is offered to the model. Default is per member, per the toolset's documentation. A member whose enabled resolves false is withheld from the served schema.

        - `zoom: optional BetaBrowserZoomConfig or null`

          `zoom`'s config overrides.

          - `defer_loading: optional boolean or null`

            Defer loading for this member. Must resolve to the same value on every enabled member of the toolset.

          - `enabled: optional boolean or null`

            Whether this member is offered to the model. Default is per member, per the toolset's documentation. A member whose enabled resolves false is withheld from the served schema.

    - `BetaToolComputerUse20241022 object`

      - `type: "computer_20241022"`

      - `display_height_px: number`

        The height of the display in pixels.

        minimum: 1

      - `display_width_px: number`

        The width of the display in pixels.

        minimum: 1

      - `name: "computer"`

        Name of the tool.

        This is how the tool will be called by the model and in `tool_use` blocks.

      - `allowed_callers: optional array of "direct" or "code_execution_20250825" or "code_execution_20260120" or "code_execution_20260521"`

        - `"direct"`

        - `"code_execution_20250825"`

        - `"code_execution_20260120"`

        - `"code_execution_20260521"`

      - `cache_control: optional BetaCacheControlEphemeral or null`

        Create a cache control breakpoint at this content block.

      - `defer_loading: optional boolean`

        If true, tool will not be included in initial system prompt. Only loaded when returned via tool_reference from tool search.

      - `display_number: optional number or null`

        The X11 display number (e.g. 0, 1) for the display.

        minimum: 0

      - `input_examples: optional array of map[unknown]`

      - `strict: optional boolean`

        When true, guarantees schema validation on tool names and inputs

    - `BetaMemoryTool20250818 object`

      - `type: "memory_20250818"`

      - `name: "memory"`

        Name of the tool.

        This is how the tool will be called by the model and in `tool_use` blocks.

      - `allowed_callers: optional array of "direct" or "code_execution_20250825" or "code_execution_20260120" or "code_execution_20260521"`

        - `"direct"`

        - `"code_execution_20250825"`

        - `"code_execution_20260120"`

        - `"code_execution_20260521"`

      - `cache_control: optional BetaCacheControlEphemeral or null`

        Create a cache control breakpoint at this content block.

      - `defer_loading: optional boolean`

        If true, tool will not be included in initial system prompt. Only loaded when returned via tool_reference from tool search.

      - `input_examples: optional array of map[unknown]`

      - `strict: optional boolean`

        When true, guarantees schema validation on tool names and inputs

    - `BetaToolComputerUse20250124 object`

      - `type: "computer_20250124"`

      - `display_height_px: number`

        The height of the display in pixels.

        minimum: 1

      - `display_width_px: number`

        The width of the display in pixels.

        minimum: 1

      - `name: "computer"`

        Name of the tool.

        This is how the tool will be called by the model and in `tool_use` blocks.

      - `allowed_callers: optional array of "direct" or "code_execution_20250825" or "code_execution_20260120" or "code_execution_20260521"`

        - `"direct"`

        - `"code_execution_20250825"`

        - `"code_execution_20260120"`

        - `"code_execution_20260521"`

      - `cache_control: optional BetaCacheControlEphemeral or null`

        Create a cache control breakpoint at this content block.

      - `defer_loading: optional boolean`

        If true, tool will not be included in initial system prompt. Only loaded when returned via tool_reference from tool search.

      - `display_number: optional number or null`

        The X11 display number (e.g. 0, 1) for the display.

        minimum: 0

      - `input_examples: optional array of map[unknown]`

      - `strict: optional boolean`

        When true, guarantees schema validation on tool names and inputs

    - `BetaToolTextEditor20241022 object`

      - `type: "text_editor_20241022"`

      - `name: "str_replace_editor"`

        Name of the tool.

        This is how the tool will be called by the model and in `tool_use` blocks.

      - `allowed_callers: optional array of "direct" or "code_execution_20250825" or "code_execution_20260120" or "code_execution_20260521"`

        - `"direct"`

        - `"code_execution_20250825"`

        - `"code_execution_20260120"`

        - `"code_execution_20260521"`

      - `cache_control: optional BetaCacheControlEphemeral or null`

        Create a cache control breakpoint at this content block.

      - `defer_loading: optional boolean`

        If true, tool will not be included in initial system prompt. Only loaded when returned via tool_reference from tool search.

      - `input_examples: optional array of map[unknown]`

      - `strict: optional boolean`

        When true, guarantees schema validation on tool names and inputs

    - `BetaToolComputerUse20251124 object`

      - `type: "computer_20251124"`

      - `display_height_px: number`

        The height of the display in pixels.

        minimum: 1

      - `display_width_px: number`

        The width of the display in pixels.

        minimum: 1

      - `name: "computer"`

        Name of the tool.

        This is how the tool will be called by the model and in `tool_use` blocks.

      - `allowed_callers: optional array of "direct" or "code_execution_20250825" or "code_execution_20260120" or "code_execution_20260521"`

        - `"direct"`

        - `"code_execution_20250825"`

        - `"code_execution_20260120"`

        - `"code_execution_20260521"`

      - `cache_control: optional BetaCacheControlEphemeral or null`

        Create a cache control breakpoint at this content block.

      - `defer_loading: optional boolean`

        If true, tool will not be included in initial system prompt. Only loaded when returned via tool_reference from tool search.

      - `display_number: optional number or null`

        The X11 display number (e.g. 0, 1) for the display.

        minimum: 0

      - `enable_zoom: optional boolean`

        Whether to enable an action to take a zoomed-in screenshot of the screen.

      - `input_examples: optional array of map[unknown]`

      - `strict: optional boolean`

        When true, guarantees schema validation on tool names and inputs

    - `BetaComputerToolset20260801 object`

      The computer toolset: a single `tools[]` entry (carrying no
      `name`) that declares the computer tool family. The model is
      served the family's tool with any members disabled via `configs`
      removed from its schema. Every member is enabled by default, zoom
      included. The single-tool options `display_number` and
      `enable_zoom` are not fields of a toolset entry — it carries only
      `type`, `configs`, and `cache_control`; zoom is controlled
      via `configs.zoom.enabled`.

      - `type: "computer_toolset_20260801"`

      - `cache_control: optional BetaCacheControlEphemeral or null`

        Create a cache control breakpoint at this content block.

      - `configs: optional BetaComputerToolsetConfigs or null`

        Sparse per-member overrides, keyed by member name. Absent, null, and {} are equivalent; a member's defaults apply wherever its key is absent.

        - `type: optional BetaComputerTypeConfig or null`

          `type`'s config overrides.

          - `defer_loading: optional boolean or null`

            Defer loading for this member. Must resolve to the same value on every enabled member of the toolset.

          - `enabled: optional boolean or null`

            Whether this member is offered to the model. Default is per member, per the toolset's documentation. A member whose enabled resolves false is withheld from the served schema.

        - `cursor_position: optional BetaComputerCursorPositionConfig or null`

          `cursor_position`'s config overrides.

          - `defer_loading: optional boolean or null`

            Defer loading for this member. Must resolve to the same value on every enabled member of the toolset.

          - `enabled: optional boolean or null`

            Whether this member is offered to the model. Default is per member, per the toolset's documentation. A member whose enabled resolves false is withheld from the served schema.

        - `double_click: optional BetaComputerDoubleClickConfig or null`

          `double_click`'s config overrides.

          - `defer_loading: optional boolean or null`

            Defer loading for this member. Must resolve to the same value on every enabled member of the toolset.

          - `enabled: optional boolean or null`

            Whether this member is offered to the model. Default is per member, per the toolset's documentation. A member whose enabled resolves false is withheld from the served schema.

        - `hold_key: optional BetaComputerHoldKeyConfig or null`

          `hold_key`'s config overrides.

          - `defer_loading: optional boolean or null`

            Defer loading for this member. Must resolve to the same value on every enabled member of the toolset.

          - `enabled: optional boolean or null`

            Whether this member is offered to the model. Default is per member, per the toolset's documentation. A member whose enabled resolves false is withheld from the served schema.

        - `key: optional BetaComputerKeyConfig or null`

          `key`'s config overrides.

          - `defer_loading: optional boolean or null`

            Defer loading for this member. Must resolve to the same value on every enabled member of the toolset.

          - `enabled: optional boolean or null`

            Whether this member is offered to the model. Default is per member, per the toolset's documentation. A member whose enabled resolves false is withheld from the served schema.

        - `left_click: optional BetaComputerLeftClickConfig or null`

          `left_click`'s config overrides.

          - `defer_loading: optional boolean or null`

            Defer loading for this member. Must resolve to the same value on every enabled member of the toolset.

          - `enabled: optional boolean or null`

            Whether this member is offered to the model. Default is per member, per the toolset's documentation. A member whose enabled resolves false is withheld from the served schema.

        - `left_click_drag: optional BetaComputerLeftClickDragConfig or null`

          `left_click_drag`'s config overrides.

          - `defer_loading: optional boolean or null`

            Defer loading for this member. Must resolve to the same value on every enabled member of the toolset.

          - `enabled: optional boolean or null`

            Whether this member is offered to the model. Default is per member, per the toolset's documentation. A member whose enabled resolves false is withheld from the served schema.

        - `left_mouse_down: optional BetaComputerLeftMouseDownConfig or null`

          `left_mouse_down`'s config overrides.

          - `defer_loading: optional boolean or null`

            Defer loading for this member. Must resolve to the same value on every enabled member of the toolset.

          - `enabled: optional boolean or null`

            Whether this member is offered to the model. Default is per member, per the toolset's documentation. A member whose enabled resolves false is withheld from the served schema.

        - `left_mouse_up: optional BetaComputerLeftMouseUpConfig or null`

          `left_mouse_up`'s config overrides.

          - `defer_loading: optional boolean or null`

            Defer loading for this member. Must resolve to the same value on every enabled member of the toolset.

          - `enabled: optional boolean or null`

            Whether this member is offered to the model. Default is per member, per the toolset's documentation. A member whose enabled resolves false is withheld from the served schema.

        - `middle_click: optional BetaComputerMiddleClickConfig or null`

          `middle_click`'s config overrides.

          - `defer_loading: optional boolean or null`

            Defer loading for this member. Must resolve to the same value on every enabled member of the toolset.

          - `enabled: optional boolean or null`

            Whether this member is offered to the model. Default is per member, per the toolset's documentation. A member whose enabled resolves false is withheld from the served schema.

        - `mouse_move: optional BetaComputerMouseMoveConfig or null`

          `mouse_move`'s config overrides.

          - `defer_loading: optional boolean or null`

            Defer loading for this member. Must resolve to the same value on every enabled member of the toolset.

          - `enabled: optional boolean or null`

            Whether this member is offered to the model. Default is per member, per the toolset's documentation. A member whose enabled resolves false is withheld from the served schema.

        - `right_click: optional BetaComputerRightClickConfig or null`

          `right_click`'s config overrides.

          - `defer_loading: optional boolean or null`

            Defer loading for this member. Must resolve to the same value on every enabled member of the toolset.

          - `enabled: optional boolean or null`

            Whether this member is offered to the model. Default is per member, per the toolset's documentation. A member whose enabled resolves false is withheld from the served schema.

        - `screenshot: optional BetaComputerScreenshotConfig or null`

          `screenshot`'s config overrides.

          - `defer_loading: optional boolean or null`

            Defer loading for this member. Must resolve to the same value on every enabled member of the toolset.

          - `enabled: optional boolean or null`

            Whether this member is offered to the model. Default is per member, per the toolset's documentation. A member whose enabled resolves false is withheld from the served schema.

        - `scroll: optional BetaComputerScrollConfig or null`

          `scroll`'s config overrides.

          - `defer_loading: optional boolean or null`

            Defer loading for this member. Must resolve to the same value on every enabled member of the toolset.

          - `enabled: optional boolean or null`

            Whether this member is offered to the model. Default is per member, per the toolset's documentation. A member whose enabled resolves false is withheld from the served schema.

        - `triple_click: optional BetaComputerTripleClickConfig or null`

          `triple_click`'s config overrides.

          - `defer_loading: optional boolean or null`

            Defer loading for this member. Must resolve to the same value on every enabled member of the toolset.

          - `enabled: optional boolean or null`

            Whether this member is offered to the model. Default is per member, per the toolset's documentation. A member whose enabled resolves false is withheld from the served schema.

        - `wait: optional BetaComputerWaitConfig or null`

          `wait`'s config overrides.

          - `defer_loading: optional boolean or null`

            Defer loading for this member. Must resolve to the same value on every enabled member of the toolset.

          - `enabled: optional boolean or null`

            Whether this member is offered to the model. Default is per member, per the toolset's documentation. A member whose enabled resolves false is withheld from the served schema.

        - `zoom: optional BetaComputerZoomConfig or null`

          `zoom`'s config overrides.

          - `defer_loading: optional boolean or null`

            Defer loading for this member. Must resolve to the same value on every enabled member of the toolset.

          - `enabled: optional boolean or null`

            Whether this member is offered to the model. Default is per member, per the toolset's documentation. A member whose enabled resolves false is withheld from the served schema.

    - `BetaToolTextEditor20250124 object`

      - `type: "text_editor_20250124"`

      - `name: "str_replace_editor"`

        Name of the tool.

        This is how the tool will be called by the model and in `tool_use` blocks.

      - `allowed_callers: optional array of "direct" or "code_execution_20250825" or "code_execution_20260120" or "code_execution_20260521"`

        - `"direct"`

        - `"code_execution_20250825"`

        - `"code_execution_20260120"`

        - `"code_execution_20260521"`

      - `cache_control: optional BetaCacheControlEphemeral or null`

        Create a cache control breakpoint at this content block.

      - `defer_loading: optional boolean`

        If true, tool will not be included in initial system prompt. Only loaded when returned via tool_reference from tool search.

      - `input_examples: optional array of map[unknown]`

      - `strict: optional boolean`

        When true, guarantees schema validation on tool names and inputs

    - `BetaToolTextEditor20250429 object`

      - `type: "text_editor_20250429"`

      - `name: "str_replace_based_edit_tool"`

        Name of the tool.

        This is how the tool will be called by the model and in `tool_use` blocks.

      - `allowed_callers: optional array of "direct" or "code_execution_20250825" or "code_execution_20260120" or "code_execution_20260521"`

        - `"direct"`

        - `"code_execution_20250825"`

        - `"code_execution_20260120"`

        - `"code_execution_20260521"`

      - `cache_control: optional BetaCacheControlEphemeral or null`

        Create a cache control breakpoint at this content block.

      - `defer_loading: optional boolean`

        If true, tool will not be included in initial system prompt. Only loaded when returned via tool_reference from tool search.

      - `input_examples: optional array of map[unknown]`

      - `strict: optional boolean`

        When true, guarantees schema validation on tool names and inputs

    - `BetaToolTextEditor20250728 object`

      - `type: "text_editor_20250728"`

      - `name: "str_replace_based_edit_tool"`

        Name of the tool.

        This is how the tool will be called by the model and in `tool_use` blocks.

      - `allowed_callers: optional array of "direct" or "code_execution_20250825" or "code_execution_20260120" or "code_execution_20260521"`

        - `"direct"`

        - `"code_execution_20250825"`

        - `"code_execution_20260120"`

        - `"code_execution_20260521"`

      - `cache_control: optional BetaCacheControlEphemeral or null`

        Create a cache control breakpoint at this content block.

      - `defer_loading: optional boolean`

        If true, tool will not be included in initial system prompt. Only loaded when returned via tool_reference from tool search.

      - `input_examples: optional array of map[unknown]`

      - `max_characters: optional number or null`

        Maximum number of characters to display when viewing a file. If not specified, defaults to displaying the full file.

        minimum: 1

      - `strict: optional boolean`

        When true, guarantees schema validation on tool names and inputs

    - `BetaWebSearchTool20250305 object`

      - `type: "web_search_20250305"`

      - `name: "web_search"`

        Name of the tool.

        This is how the tool will be called by the model and in `tool_use` blocks.

      - `allowed_callers: optional array of "direct" or "code_execution_20250825" or "code_execution_20260120" or "code_execution_20260521"`

        - `"direct"`

        - `"code_execution_20250825"`

        - `"code_execution_20260120"`

        - `"code_execution_20260521"`

      - `allowed_domains: optional array of string or null`

        If provided, only these domains will be included in results. Cannot be used alongside `blocked_domains`.

      - `blocked_domains: optional array of string or null`

        If provided, these domains will never appear in results. Cannot be used alongside `allowed_domains`.

      - `cache_control: optional BetaCacheControlEphemeral or null`

        Create a cache control breakpoint at this content block.

      - `defer_loading: optional boolean`

        If true, tool will not be included in initial system prompt. Only loaded when returned via tool_reference from tool search.

      - `max_uses: optional number or null`

        Maximum number of times the tool can be used in the API request.

        minimum: 1

      - `strict: optional boolean`

        When true, guarantees schema validation on tool names and inputs

      - `user_location: optional BetaUserLocation or null`

        Parameters for the user's location. Used to provide more relevant search results.

        - `type: "approximate"`

        - `city: optional string or null`

          The city of the user.

          minLength: 1, maxLength: 255

        - `country: optional string or null`

          The two letter [ISO country code](https://en.wikipedia.org/wiki/ISO_3166-1_alpha-2) of the user.

          minLength: 2, maxLength: 2

        - `region: optional string or null`

          The region of the user.

          minLength: 1, maxLength: 255

        - `timezone: optional string or null`

          The [IANA timezone](https://nodatime.org/TimeZones) of the user.

          minLength: 1, maxLength: 255

    - `BetaWebFetchTool20250910 object`

      - `type: "web_fetch_20250910"`

      - `name: "web_fetch"`

        Name of the tool.

        This is how the tool will be called by the model and in `tool_use` blocks.

      - `allowed_callers: optional array of "direct" or "code_execution_20250825" or "code_execution_20260120" or "code_execution_20260521"`

        - `"direct"`

        - `"code_execution_20250825"`

        - `"code_execution_20260120"`

        - `"code_execution_20260521"`

      - `allowed_domains: optional array of string or null`

        List of domains to allow fetching from

      - `blocked_domains: optional array of string or null`

        List of domains to block fetching from

      - `cache_control: optional BetaCacheControlEphemeral or null`

        Create a cache control breakpoint at this content block.

      - `citations: optional BetaCitationsConfigParam or null`

        Citations configuration for fetched documents. Citations are disabled by default.

        - `enabled: optional boolean`

      - `defer_loading: optional boolean`

        If true, tool will not be included in initial system prompt. Only loaded when returned via tool_reference from tool search.

      - `max_content_tokens: optional number or null`

        Maximum number of tokens used by including web page text content in the context. The limit is approximate and does not apply to binary content such as PDFs.

        minimum: 1

      - `max_uses: optional number or null`

        Maximum number of times the tool can be used in the API request.

        minimum: 1

      - `strict: optional boolean`

        When true, guarantees schema validation on tool names and inputs

      - `url_sources: optional BetaWebFetchURLSources or null`

        Which sources contribute to the set of URLs the tool may fetch. Omitted means every source.

        - `client_tool_results: optional BetaWebFetchURLSourceAll or BetaWebFetchURLSourceNone or BetaWebFetchURLSourceOnly or BetaWebFetchURLSourceExcept`

          Which client tools' results contribute fetchable URLs: "all", "none", or an only or except list of client tool names from tools[].

          - `BetaWebFetchURLSourceAll object`

            The `url_sources` variant under which a source contributes in
            full: every result of the tool filter's source, or all user input.

            - `type: "all"`

          - `BetaWebFetchURLSourceNone object`

            The `url_sources` variant under which a source contributes nothing:
            no result of the tool filter's source, or no user input.

            - `type: "none"`

          - `BetaWebFetchURLSourceOnly object`

            The tool filter variant under which only the named tools' results
            contribute.

            - `type: "only"`

            - `tools: array of BetaWebFetchURLSourceToolReference`

              - `type: "tool_reference"`

              - `name: string`

          - `BetaWebFetchURLSourceExcept object`

            The tool filter variant under which every result but the named
            tools' contributes.

            - `type: "except"`

            - `tools: array of BetaWebFetchURLSourceToolReference`

              - `type: "tool_reference"`

              - `name: string`

        - `server_tool_results: optional BetaWebFetchURLSourceAll or BetaWebFetchURLSourceNone or BetaWebFetchURLSourceOnly or BetaWebFetchURLSourceExcept`

          Which server tools' results contribute fetchable URLs: "all", "none", or an only or except list of server tool names from tools[]; only web_search and web_fetch results ever contribute.

          - `BetaWebFetchURLSourceAll object`

            The `url_sources` variant under which a source contributes in
            full: every result of the tool filter's source, or all user input.

          - `BetaWebFetchURLSourceNone object`

            The `url_sources` variant under which a source contributes nothing:
            no result of the tool filter's source, or no user input.

          - `BetaWebFetchURLSourceOnly object`

            The tool filter variant under which only the named tools' results
            contribute.

          - `BetaWebFetchURLSourceExcept object`

            The tool filter variant under which every result but the named
            tools' contributes.

        - `user_input: optional BetaWebFetchURLSourceAll or BetaWebFetchURLSourceNone`

          Whether URLs in user messages are fetchable: "all" or "none".

          - `BetaWebFetchURLSourceAll object`

            The `url_sources` variant under which a source contributes in
            full: every result of the tool filter's source, or all user input.

          - `BetaWebFetchURLSourceNone object`

            The `url_sources` variant under which a source contributes nothing:
            no result of the tool filter's source, or no user input.

    - `BetaWebSearchTool20260209 object`

      - `type: "web_search_20260209"`

      - `name: "web_search"`

        Name of the tool.

        This is how the tool will be called by the model and in `tool_use` blocks.

      - `allowed_callers: optional array of "direct" or "code_execution_20250825" or "code_execution_20260120" or "code_execution_20260521"`

        - `"direct"`

        - `"code_execution_20250825"`

        - `"code_execution_20260120"`

        - `"code_execution_20260521"`

      - `allowed_domains: optional array of string or null`

        If provided, only these domains will be included in results. Cannot be used alongside `blocked_domains`.

      - `blocked_domains: optional array of string or null`

        If provided, these domains will never appear in results. Cannot be used alongside `allowed_domains`.

      - `cache_control: optional BetaCacheControlEphemeral or null`

        Create a cache control breakpoint at this content block.

      - `defer_loading: optional boolean`

        If true, tool will not be included in initial system prompt. Only loaded when returned via tool_reference from tool search.

      - `max_uses: optional number or null`

        Maximum number of times the tool can be used in the API request.

        minimum: 1

      - `strict: optional boolean`

        When true, guarantees schema validation on tool names and inputs

      - `user_location: optional BetaUserLocation or null`

        Parameters for the user's location. Used to provide more relevant search results.

    - `BetaWebFetchTool20260209 object`

      - `type: "web_fetch_20260209"`

      - `name: "web_fetch"`

        Name of the tool.

        This is how the tool will be called by the model and in `tool_use` blocks.

      - `allowed_callers: optional array of "direct" or "code_execution_20250825" or "code_execution_20260120" or "code_execution_20260521"`

        - `"direct"`

        - `"code_execution_20250825"`

        - `"code_execution_20260120"`

        - `"code_execution_20260521"`

      - `allowed_domains: optional array of string or null`

        List of domains to allow fetching from

      - `blocked_domains: optional array of string or null`

        List of domains to block fetching from

      - `cache_control: optional BetaCacheControlEphemeral or null`

        Create a cache control breakpoint at this content block.

      - `citations: optional BetaCitationsConfigParam or null`

        Citations configuration for fetched documents. Citations are disabled by default.

      - `defer_loading: optional boolean`

        If true, tool will not be included in initial system prompt. Only loaded when returned via tool_reference from tool search.

      - `max_content_tokens: optional number or null`

        Maximum number of tokens used by including web page text content in the context. The limit is approximate and does not apply to binary content such as PDFs.

        minimum: 1

      - `max_uses: optional number or null`

        Maximum number of times the tool can be used in the API request.

        minimum: 1

      - `strict: optional boolean`

        When true, guarantees schema validation on tool names and inputs

      - `url_sources: optional BetaWebFetchURLSources or null`

        Which sources contribute to the set of URLs the tool may fetch. Omitted means every source.

    - `BetaWebFetchTool20260309 object`

      Web fetch tool with use_cache parameter for bypassing cached content.

      - `type: "web_fetch_20260309"`

      - `name: "web_fetch"`

        Name of the tool.

        This is how the tool will be called by the model and in `tool_use` blocks.

      - `allowed_callers: optional array of "direct" or "code_execution_20250825" or "code_execution_20260120" or "code_execution_20260521"`

        - `"direct"`

        - `"code_execution_20250825"`

        - `"code_execution_20260120"`

        - `"code_execution_20260521"`

      - `allowed_domains: optional array of string or null`

        List of domains to allow fetching from

      - `blocked_domains: optional array of string or null`

        List of domains to block fetching from

      - `cache_control: optional BetaCacheControlEphemeral or null`

        Create a cache control breakpoint at this content block.

      - `citations: optional BetaCitationsConfigParam or null`

        Citations configuration for fetched documents. Citations are disabled by default.

      - `defer_loading: optional boolean`

        If true, tool will not be included in initial system prompt. Only loaded when returned via tool_reference from tool search.

      - `max_content_tokens: optional number or null`

        Maximum number of tokens used by including web page text content in the context. The limit is approximate and does not apply to binary content such as PDFs.

        minimum: 1

      - `max_uses: optional number or null`

        Maximum number of times the tool can be used in the API request.

        minimum: 1

      - `strict: optional boolean`

        When true, guarantees schema validation on tool names and inputs

      - `url_sources: optional BetaWebFetchURLSources or null`

        Which sources contribute to the set of URLs the tool may fetch. Omitted means every source.

      - `use_cache: optional boolean`

        Whether to use cached content. Set to false to bypass the cache and fetch fresh content. Only set to false when the user explicitly requests fresh content or when fetching rapidly-changing sources.

    - `BetaWebSearchTool20260318 object`

      - `type: "web_search_20260318"`

      - `name: "web_search"`

        Name of the tool.

        This is how the tool will be called by the model and in `tool_use` blocks.

      - `allowed_callers: optional array of "direct" or "code_execution_20250825" or "code_execution_20260120" or "code_execution_20260521"`

        - `"direct"`

        - `"code_execution_20250825"`

        - `"code_execution_20260120"`

        - `"code_execution_20260521"`

      - `allowed_domains: optional array of string or null`

        If provided, only these domains will be included in results. Cannot be used alongside `blocked_domains`.

      - `blocked_domains: optional array of string or null`

        If provided, these domains will never appear in results. Cannot be used alongside `allowed_domains`.

      - `cache_control: optional BetaCacheControlEphemeral or null`

        Create a cache control breakpoint at this content block.

      - `defer_loading: optional boolean`

        If true, tool will not be included in initial system prompt. Only loaded when returned via tool_reference from tool search.

      - `max_uses: optional number or null`

        Maximum number of times the tool can be used in the API request.

        minimum: 1

      - `response_inclusion: optional "full" or "excluded"`

        How this tool's result blocks appear in the API response when the result was consumed by a completed code_execution call in the same turn. 'full' returns the complete content (default). 'excluded' drops the nested server_tool_use and result block pair entirely. Results from direct calls, or from code_execution calls that paused before completing, are always returned in full so they can be sent back on the next turn.

        - `"full"`

        - `"excluded"`

      - `strict: optional boolean`

        When true, guarantees schema validation on tool names and inputs

      - `user_location: optional BetaUserLocation or null`

        Parameters for the user's location. Used to provide more relevant search results.

    - `BetaWebFetchTool20260318 object`

      - `type: "web_fetch_20260318"`

      - `name: "web_fetch"`

        Name of the tool.

        This is how the tool will be called by the model and in `tool_use` blocks.

      - `allowed_callers: optional array of "direct" or "code_execution_20250825" or "code_execution_20260120" or "code_execution_20260521"`

        - `"direct"`

        - `"code_execution_20250825"`

        - `"code_execution_20260120"`

        - `"code_execution_20260521"`

      - `allowed_domains: optional array of string or null`

        List of domains to allow fetching from

      - `blocked_domains: optional array of string or null`

        List of domains to block fetching from

      - `cache_control: optional BetaCacheControlEphemeral or null`

        Create a cache control breakpoint at this content block.

      - `citations: optional BetaCitationsConfigParam or null`

        Citations configuration for fetched documents. Citations are disabled by default.

      - `defer_loading: optional boolean`

        If true, tool will not be included in initial system prompt. Only loaded when returned via tool_reference from tool search.

      - `max_content_tokens: optional number or null`

        Maximum number of tokens used by including web page text content in the context. The limit is approximate and does not apply to binary content such as PDFs.

        minimum: 1

      - `max_uses: optional number or null`

        Maximum number of times the tool can be used in the API request.

        minimum: 1

      - `response_inclusion: optional "full" or "excluded"`

        How this tool's result blocks appear in the API response when the result was consumed by a completed code_execution call in the same turn. 'full' returns the complete content (default). 'excluded' drops the nested server_tool_use and result block pair entirely. Results from direct calls, or from code_execution calls that paused before completing, are always returned in full so they can be sent back on the next turn.

        - `"full"`

        - `"excluded"`

      - `strict: optional boolean`

        When true, guarantees schema validation on tool names and inputs

      - `url_sources: optional BetaWebFetchURLSources or null`

        Which sources contribute to the set of URLs the tool may fetch. Omitted means every source.

      - `use_cache: optional boolean`

        Whether to use cached content. Set to false to bypass the cache and fetch fresh content. Only set to false when the user explicitly requests fresh content or when fetching rapidly-changing sources.

    - `BetaAdvisorTool20260301 object`

      - `type: "advisor_20260301"`

      - `model: Model`

        The model that will complete your prompt.

        See [models](https://docs.anthropic.com/en/docs/models-overview) for additional details and options.

        - `"claude-opus-5-6"`

          Powerful intelligence for coding, knowledge work, and long-running agents

        - `"claude-sonnet-5-6"`

          Efficient model for coding and agents

        - `"claude-fable-5-2"`

          Built for the most ambitious work in coding, enterprise workflows, and the sciences

        - `"claude-mythos-5-2"`

          Built for the most demanding cybersecurity and life sciences research, available through verification programs

        - `"claude-haiku-5-5"`

          Fastest model for high-volume, real-time tasks

        - `"claude-sonnet-5-5"`

          Efficient model for coding and agents

        - `"claude-fable-5-1"`

          Frontier intelligence for ambitious tasks across coding, scientific discovery, and enterprise workflows

        - `"claude-opus-5-5"`

          Powerful intelligence for coding, knowledge work, and long-running agents

        - `"claude-mythos-5-1"`

          Our most capable model for cybersecurity and biology research, available through trusted access programs

        - `"claude-sonnet-5"`

          Efficient model for coding and agents

        - `"claude-fable-5"`

          Next generation of intelligence for the hardest knowledge work and coding problems

        - `"claude-mythos-5"`

          Most capable model for cybersecurity and biology research

        - `"claude-opus-5"`

          Powerful intelligence for long-running agents and coding

        - `"claude-opus-4-8"`

          Powerful intelligence for long-running agents and coding

        - `"claude-opus-4-7"`

          Powerful intelligence for long-running agents and coding

        - `"claude-opus-4-6"`

          Powerful intelligence for long-running agents and coding

        - `"claude-sonnet-4-6"`

          Best combination of speed and intelligence

        - `"claude-haiku-4-5"`

        - `"claude-haiku-4-5-20251001"`

        - `"claude-opus-4-5"`

          **Deprecated**: Will reach end-of-life on January 22, 2027. Please migrate to claude-opus-5-5. Visit https://docs.anthropic.com/en/docs/resources/model-deprecations for more information.

          Powerful intelligence for long-running agents and coding

        - `"claude-opus-4-5-20251101"`

          **Deprecated**: Will reach end-of-life on January 22, 2027. Please migrate to claude-opus-5-5. Visit https://docs.anthropic.com/en/docs/resources/model-deprecations for more information.

          Powerful intelligence for long-running agents and coding

        - `string`

      - `name: "advisor"`

        Name of the tool.

        This is how the tool will be called by the model and in `tool_use` blocks.

      - `allowed_callers: optional array of "direct" or "code_execution_20250825" or "code_execution_20260120" or "code_execution_20260521"`

        - `"direct"`

        - `"code_execution_20250825"`

        - `"code_execution_20260120"`

        - `"code_execution_20260521"`

      - `cache_control: optional BetaCacheControlEphemeral or null`

        Create a cache control breakpoint at this content block.

      - `caching: optional BetaCacheControlEphemeral or null`

        Caching for the advisor's own prompt. When set, each advisor call writes a cache entry at the given TTL so subsequent calls in the same conversation read the stable prefix. When omitted, the advisor prompt is not cached.

      - `defer_loading: optional boolean`

        If true, tool will not be included in initial system prompt. Only loaded when returned via tool_reference from tool search.

      - `max_tokens: optional number or null`

        Bounds the advisor's total output (thinking + text) per call. When the advisor hits this cap, the returned advisor_result or advisor_redacted_result block carries stop_reason='max_tokens', and a truncation note is appended to the advice text the worker model sees (inside the encrypted blob in redacted mode). When set, the API also passes the advisor its remaining-token budget, so the advisor shapes its output toward the cap. When omitted, the advisor model's default output cap applies and the API doesn't pass a budget.

        minimum: 1024

      - `max_uses: optional number or null`

        Maximum number of times the tool can be used in the API request.

        minimum: 1

      - `strict: optional boolean`

        When true, guarantees schema validation on tool names and inputs

    - `BetaToolSearchToolBM25_20251119 object`

      - `type: "tool_search_tool_bm25_20251119" or "tool_search_tool_bm25"`

        - `"tool_search_tool_bm25_20251119"`

        - `"tool_search_tool_bm25"`

      - `name: "tool_search_tool_bm25"`

        Name of the tool.

        This is how the tool will be called by the model and in `tool_use` blocks.

      - `allowed_callers: optional array of "direct" or "code_execution_20250825" or "code_execution_20260120" or "code_execution_20260521"`

        - `"direct"`

        - `"code_execution_20250825"`

        - `"code_execution_20260120"`

        - `"code_execution_20260521"`

      - `cache_control: optional BetaCacheControlEphemeral or null`

        Create a cache control breakpoint at this content block.

      - `defer_loading: optional boolean`

        If true, tool will not be included in initial system prompt. Only loaded when returned via tool_reference from tool search.

      - `strict: optional boolean`

        When true, guarantees schema validation on tool names and inputs

    - `BetaToolSearchToolRegex20251119 object`

      - `type: "tool_search_tool_regex_20251119" or "tool_search_tool_regex"`

        - `"tool_search_tool_regex_20251119"`

        - `"tool_search_tool_regex"`

      - `name: "tool_search_tool_regex"`

        Name of the tool.

        This is how the tool will be called by the model and in `tool_use` blocks.

      - `allowed_callers: optional array of "direct" or "code_execution_20250825" or "code_execution_20260120" or "code_execution_20260521"`

        - `"direct"`

        - `"code_execution_20250825"`

        - `"code_execution_20260120"`

        - `"code_execution_20260521"`

      - `cache_control: optional BetaCacheControlEphemeral or null`

        Create a cache control breakpoint at this content block.

      - `defer_loading: optional boolean`

        If true, tool will not be included in initial system prompt. Only loaded when returned via tool_reference from tool search.

      - `strict: optional boolean`

        When true, guarantees schema validation on tool names and inputs

    - `BetaMCPToolset object`

      Configuration for a group of tools from an MCP server.

      Allows configuring enabled status and defer_loading for all tools
      from an MCP server, with optional per-tool overrides.

      - `type: "mcp_toolset"`

      - `mcp_server_name: string`

        Name of the MCP server to configure tools for

        minLength: 1, maxLength: 255

      - `cache_control: optional BetaCacheControlEphemeral or null`

        Create a cache control breakpoint at this content block.

      - `configs: optional map[BetaMCPToolConfig] or null`

        Configuration overrides for specific tools, keyed by tool name

        - `defer_loading: optional boolean`

        - `enabled: optional boolean`

      - `default_config: optional BetaMCPToolDefaultConfig`

        Default configuration applied to all tools from this server

        - `defer_loading: optional boolean`

        - `enabled: optional boolean`

      - `tools: optional array of BetaMCPToolParam or null`

        The server's tool listing, pinned: when present, the server is not asked for its tools before sampling and exactly these entries, with `default_config` and `configs` applied, are the toolset's tools. Copy it from the `mcp_tool_listing` block of an earlier response.

        - `input_schema: map[unknown]`

          The tool's input schema as the MCP server lists it, verbatim.

        - `name: string`

          The tool's name as the MCP server lists it (not prefixed with the server name).

          minLength: 1

        - `description: optional string or null`

          The tool's description as the MCP server lists it.

    - `BetaWaitTool20261101 object`

      The tool that the model calls when it has nothing to do until a running
      tool call has a result.

      Declare it from the first request of a conversation, so that `tools` does not
      change midway. A request must declare it once `messages` holds a `tool_result`
      whose `status` is `running`, or a later result for the same call.

      The API does not wait. After a `wait` call, send your next request when a
      result is ready, or when any `timeout_seconds` in the `wait` call's input or
      your `max_wait_seconds` has passed. In that request, answer the `wait` call
      with a `tool_result` of its own, and send each ready result as a `tool_result`
      with the `tool_use_id` of the call that it belongs to.

      - `type: "wait_20261101"`

      - `name: "wait"`

        Name of the tool.

        This is how the tool will be called by the model and in `tool_use` blocks.

      - `cache_control: optional BetaCacheControlEphemeral or null`

        Create a cache control breakpoint at this content block.

      - `max_wait_seconds: optional number`

        The longest that one wait may last, in seconds. The model is told this limit. The API does not enforce it, so your code must end the wait.

        minimum: 1, maximum: 86400

### Beta Tool Change Tool Reference

- `BetaToolChangeToolReference object`

  Reference to a single tool, by the name the model uses to call it: a
  tool declared in `tools` or defined by an earlier `tool_addition`
  block. Does not accept the composed `{server}_{name}` form the server
  assigns to MCP-resolved tools; use `mcp_tool_reference` or
  `mcp_toolset_reference` for those.

  - `type: "tool_reference"`

  - `name: string`

    pattern: ^[a-zA-Z0-9_-]{1,128}$

### Beta Tool Choice

- `BetaToolChoice = BetaToolChoiceAuto or BetaToolChoiceAny or BetaToolChoiceTool or BetaToolChoiceNone`

  How the model should use the provided tools. The model can use a specific tool, any available tool, decide by itself, or not use tools at all.

  - `BetaToolChoiceAuto object`

    The model will automatically decide whether to use tools.

    - `type: "auto"`

    - `disable_parallel_tool_use: optional boolean`

      Whether to disable parallel tool use.

      Defaults to `false`. If set to `true`, the model will output at most one tool use.

  - `BetaToolChoiceAny object`

    The model will use any available tools.

    - `type: "any"`

    - `disable_parallel_tool_use: optional boolean`

      Whether to disable parallel tool use.

      Defaults to `false`. If set to `true`, the model will output exactly one tool use.

  - `BetaToolChoiceTool object`

    The model will use the specified tool with `tool_choice.name`.

    - `type: "tool"`

    - `name: string`

      The name of the tool to use.

    - `disable_parallel_tool_use: optional boolean`

      Whether to disable parallel tool use.

      Defaults to `false`. If set to `true`, the model will output exactly one tool use.

  - `BetaToolChoiceNone object`

    The model will not be allowed to use tools.

    - `type: "none"`

### Beta Tool Choice Any

- `BetaToolChoiceAny object`

  The model will use any available tools.

  - `type: "any"`

  - `disable_parallel_tool_use: optional boolean`

    Whether to disable parallel tool use.

    Defaults to `false`. If set to `true`, the model will output exactly one tool use.

### Beta Tool Choice Auto

- `BetaToolChoiceAuto object`

  The model will automatically decide whether to use tools.

  - `type: "auto"`

  - `disable_parallel_tool_use: optional boolean`

    Whether to disable parallel tool use.

    Defaults to `false`. If set to `true`, the model will output at most one tool use.

### Beta Tool Choice None

- `BetaToolChoiceNone object`

  The model will not be allowed to use tools.

  - `type: "none"`

### Beta Tool Choice Tool

- `BetaToolChoiceTool object`

  The model will use the specified tool with `tool_choice.name`.

  - `type: "tool"`

  - `name: string`

    The name of the tool to use.

  - `disable_parallel_tool_use: optional boolean`

    Whether to disable parallel tool use.

    Defaults to `false`. If set to `true`, the model will output exactly one tool use.

### Beta Tool Computer Use 20241022

- `BetaToolComputerUse20241022 object`

  - `type: "computer_20241022"`

  - `display_height_px: number`

    The height of the display in pixels.

    minimum: 1

  - `display_width_px: number`

    The width of the display in pixels.

    minimum: 1

  - `name: "computer"`

    Name of the tool.

    This is how the tool will be called by the model and in `tool_use` blocks.

  - `allowed_callers: optional array of "direct" or "code_execution_20250825" or "code_execution_20260120" or "code_execution_20260521"`

    - `"direct"`

    - `"code_execution_20250825"`

    - `"code_execution_20260120"`

    - `"code_execution_20260521"`

  - `cache_control: optional BetaCacheControlEphemeral or null`

    Create a cache control breakpoint at this content block.

    - `type: "ephemeral"`

    - `ttl: optional "5m" or "1h"`

      The time-to-live for the cache control breakpoint.

      This may be one the following values:

      - `5m`: 5 minutes
      - `1h`: 1 hour

      Defaults to `5m`. See [prompt caching pricing](https://platform.claude.com/docs/en/build-with-claude/prompt-caching?sdk=http) for details.

      - `"5m"`

      - `"1h"`

  - `defer_loading: optional boolean`

    If true, tool will not be included in initial system prompt. Only loaded when returned via tool_reference from tool search.

  - `display_number: optional number or null`

    The X11 display number (e.g. 0, 1) for the display.

    minimum: 0

  - `input_examples: optional array of map[unknown]`

  - `strict: optional boolean`

    When true, guarantees schema validation on tool names and inputs

### Beta Tool Computer Use 20250124

- `BetaToolComputerUse20250124 object`

  - `type: "computer_20250124"`

  - `display_height_px: number`

    The height of the display in pixels.

    minimum: 1

  - `display_width_px: number`

    The width of the display in pixels.

    minimum: 1

  - `name: "computer"`

    Name of the tool.

    This is how the tool will be called by the model and in `tool_use` blocks.

  - `allowed_callers: optional array of "direct" or "code_execution_20250825" or "code_execution_20260120" or "code_execution_20260521"`

    - `"direct"`

    - `"code_execution_20250825"`

    - `"code_execution_20260120"`

    - `"code_execution_20260521"`

  - `cache_control: optional BetaCacheControlEphemeral or null`

    Create a cache control breakpoint at this content block.

    - `type: "ephemeral"`

    - `ttl: optional "5m" or "1h"`

      The time-to-live for the cache control breakpoint.

      This may be one the following values:

      - `5m`: 5 minutes
      - `1h`: 1 hour

      Defaults to `5m`. See [prompt caching pricing](https://platform.claude.com/docs/en/build-with-claude/prompt-caching?sdk=http) for details.

      - `"5m"`

      - `"1h"`

  - `defer_loading: optional boolean`

    If true, tool will not be included in initial system prompt. Only loaded when returned via tool_reference from tool search.

  - `display_number: optional number or null`

    The X11 display number (e.g. 0, 1) for the display.

    minimum: 0

  - `input_examples: optional array of map[unknown]`

  - `strict: optional boolean`

    When true, guarantees schema validation on tool names and inputs

### Beta Tool Computer Use 20251124

- `BetaToolComputerUse20251124 object`

  - `type: "computer_20251124"`

  - `display_height_px: number`

    The height of the display in pixels.

    minimum: 1

  - `display_width_px: number`

    The width of the display in pixels.

    minimum: 1

  - `name: "computer"`

    Name of the tool.

    This is how the tool will be called by the model and in `tool_use` blocks.

  - `allowed_callers: optional array of "direct" or "code_execution_20250825" or "code_execution_20260120" or "code_execution_20260521"`

    - `"direct"`

    - `"code_execution_20250825"`

    - `"code_execution_20260120"`

    - `"code_execution_20260521"`

  - `cache_control: optional BetaCacheControlEphemeral or null`

    Create a cache control breakpoint at this content block.

    - `type: "ephemeral"`

    - `ttl: optional "5m" or "1h"`

      The time-to-live for the cache control breakpoint.

      This may be one the following values:

      - `5m`: 5 minutes
      - `1h`: 1 hour

      Defaults to `5m`. See [prompt caching pricing](https://platform.claude.com/docs/en/build-with-claude/prompt-caching?sdk=http) for details.

      - `"5m"`

      - `"1h"`

  - `defer_loading: optional boolean`

    If true, tool will not be included in initial system prompt. Only loaded when returned via tool_reference from tool search.

  - `display_number: optional number or null`

    The X11 display number (e.g. 0, 1) for the display.

    minimum: 0

  - `enable_zoom: optional boolean`

    Whether to enable an action to take a zoomed-in screenshot of the screen.

  - `input_examples: optional array of map[unknown]`

  - `strict: optional boolean`

    When true, guarantees schema validation on tool names and inputs

### Beta Tool Reference Block

- `BetaToolReferenceBlock object`

  - `type: "tool_reference"`

    default: tool_reference

  - `tool_name: string`

    minLength: 1, maxLength: 256, pattern: ^[a-zA-Z0-9_-]{1,256}$

### Beta Tool Reference Block Param

- `BetaToolReferenceBlockParam object`

  Tool reference block that can be included in tool_result content.

  - `type: "tool_reference"`

  - `tool_name: string`

    minLength: 1, maxLength: 256, pattern: ^[a-zA-Z0-9_-]{1,256}$

  - `cache_control: optional BetaCacheControlEphemeral or null`

    Create a cache control breakpoint at this content block.

    - `type: "ephemeral"`

    - `ttl: optional "5m" or "1h"`

      The time-to-live for the cache control breakpoint.

      This may be one the following values:

      - `5m`: 5 minutes
      - `1h`: 1 hour

      Defaults to `5m`. See [prompt caching pricing](https://platform.claude.com/docs/en/build-with-claude/prompt-caching?sdk=http) for details.

      - `"5m"`

      - `"1h"`

### Beta Tool Result Block Param

- `BetaToolResultBlockParam object`

  - `type: "tool_result"`

  - `tool_use_id: string`

    pattern: ^[a-zA-Z0-9_-]+$

  - `cache_control: optional BetaCacheControlEphemeral or null`

    Create a cache control breakpoint at this content block.

    - `type: "ephemeral"`

    - `ttl: optional "5m" or "1h"`

      The time-to-live for the cache control breakpoint.

      This may be one the following values:

      - `5m`: 5 minutes
      - `1h`: 1 hour

      Defaults to `5m`. See [prompt caching pricing](https://platform.claude.com/docs/en/build-with-claude/prompt-caching?sdk=http) for details.

      - `"5m"`

      - `"1h"`

  - `content: optional string or array of BetaTextBlockParam or BetaImageBlockParam or BetaSearchResultBlockParam or 3 more`

    - `string`

    - `array of BetaTextBlockParam or BetaImageBlockParam or BetaSearchResultBlockParam or 3 more`

      - `BetaTextBlockParam object`

        - `type: "text"`

        - `text: string`

          minLength: 1

        - `cache_control: optional BetaCacheControlEphemeral or null`

          Create a cache control breakpoint at this content block.

        - `citations: optional array of BetaTextCitationParam or null`

          - `BetaCitationCharLocationParam object`

            - `type: "char_location"`

            - `cited_text: string`

            - `document_index: number`

              minimum: 0

            - `document_title: string or null`

              minLength: 1, maxLength: 500

            - `end_char_index: number`

            - `start_char_index: number`

              minimum: 0

          - `BetaCitationPageLocationParam object`

            - `type: "page_location"`

            - `cited_text: string`

            - `document_index: number`

              minimum: 0

            - `document_title: string or null`

              minLength: 1, maxLength: 500

            - `end_page_number: number`

            - `start_page_number: number`

              minimum: 1

          - `BetaCitationContentBlockLocationParam object`

            - `type: "content_block_location"`

            - `cited_text: string`

              The full text of the cited block range, concatenated.

              Always equals the contents of `content[start_block_index:end_block_index]` joined together. The text block is the minimal citable unit; this field is never a substring of a single block. Not counted toward output tokens, and not counted toward input tokens when sent back in subsequent turns.

            - `document_index: number`

              minimum: 0

            - `document_title: string or null`

              minLength: 1, maxLength: 500

            - `end_block_index: number`

              Exclusive 0-based end index of the cited block range in the source's `content` array.

              Always greater than `start_block_index`; a single-block citation has `end_block_index = start_block_index + 1`.

            - `start_block_index: number`

              0-based index of the first cited block in the source's `content` array.

              minimum: 0

          - `BetaCitationWebSearchResultLocationParam object`

            - `type: "web_search_result_location"`

            - `cited_text: string`

            - `encrypted_index: string`

            - `title: string or null`

              minLength: 1, maxLength: 512

            - `url: string`

              minLength: 1

          - `BetaCitationSearchResultLocationParam object`

            - `type: "search_result_location"`

            - `cited_text: string`

              The full text of the cited block range, concatenated.

              Always equals the contents of `content[start_block_index:end_block_index]` joined together. The text block is the minimal citable unit; this field is never a substring of a single block. Not counted toward output tokens, and not counted toward input tokens when sent back in subsequent turns.

            - `end_block_index: number`

              Exclusive 0-based end index of the cited block range in the source's `content` array.

              Always greater than `start_block_index`; a single-block citation has `end_block_index = start_block_index + 1`.

            - `search_result_index: number`

              0-based index of the cited search result among all `search_result` content blocks in the request, in the order they appear across messages and tool results.

              Counted separately from `document_index`; server-side web search results are not included in this count.

              minimum: 0

            - `source: string`

            - `start_block_index: number`

              0-based index of the first cited block in the source's `content` array.

              minimum: 0

            - `title: string or null`

      - `BetaImageBlockParam object`

        - `type: "image"`

        - `source: BetaBase64ImageSource or BetaURLImageSource or BetaFileImageSource`

          - `BetaBase64ImageSource object`

            - `type: "base64"`

            - `data: string`

              format: byte

            - `media_type: "image/jpeg" or "image/png" or "image/gif" or "image/webp"`

              - `"image/jpeg"`

              - `"image/png"`

              - `"image/gif"`

              - `"image/webp"`

          - `BetaURLImageSource object`

            - `type: "url"`

            - `url: string`

          - `BetaFileImageSource object`

            - `type: "file"`

            - `file_id: string`

        - `cache_control: optional BetaCacheControlEphemeral or null`

          Create a cache control breakpoint at this content block.

        - `transformations: optional BetaImageTransformationsParam or null`

          Configures the transformations the server applies to this image before the model observes it. Each key names a condition the server transforms images for; its value selects the transformation applied. Omitted keys keep their default behavior, and an empty object is equivalent to omitting the field.

          - `oversized_image: optional "downsize" or "error"`

            What the server does when this image exceeds the model's maximum image size. `"downsize"` (the default) scales the image down to fit, which changes the dimensions the model observes without telling you. `"error"` instead rejects the request with a 400 error naming the image's dimensions and the largest dimensions that fit, so you can scale the image deliberately — your image is never silently scaled down.

            - `"downsize"`

            - `"error"`

      - `BetaSearchResultBlockParam object`

        - `type: "search_result"`

        - `content: array of BetaTextBlockParam`

          - `type: "text"`

          - `text: string`

            minLength: 1

          - `cache_control: optional BetaCacheControlEphemeral or null`

            Create a cache control breakpoint at this content block.

          - `citations: optional array of BetaTextCitationParam or null`

        - `source: string`

        - `title: string`

        - `cache_control: optional BetaCacheControlEphemeral or null`

          Create a cache control breakpoint at this content block.

        - `citations: optional BetaCitationsConfigParam`

          - `enabled: optional boolean`

      - `BetaRequestDocumentBlock object`

        - `type: "document"`

        - `source: BetaBase64PDFSource or BetaPlainTextSource or BetaContentBlockSource or 2 more`

          - `BetaBase64PDFSource object`

            - `type: "base64"`

            - `data: string`

              format: byte

            - `media_type: "application/pdf"`

          - `BetaPlainTextSource object`

            - `type: "text"`

            - `data: string`

            - `media_type: "text/plain"`

          - `BetaContentBlockSource object`

            - `type: "content"`

            - `content: string or array of BetaContentBlockSourceContent`

              - `string`

              - `BetaContentBlockSourceContent = array of BetaContentBlockSourceContent`

                - `BetaTextBlockParam object`

                - `BetaImageBlockParam object`

          - `BetaURLPDFSource object`

            - `type: "url"`

            - `url: string`

          - `BetaFileDocumentSource object`

            - `type: "file"`

            - `file_id: string`

        - `cache_control: optional BetaCacheControlEphemeral or null`

          Create a cache control breakpoint at this content block.

        - `citations: optional BetaCitationsConfigParam or null`

        - `context: optional string or null`

          minLength: 1

        - `title: optional string or null`

          minLength: 1, maxLength: 500

      - `BetaToolReferenceBlockParam object`

        Tool reference block that can be included in tool_result content.

        - `type: "tool_reference"`

        - `tool_name: string`

          minLength: 1, maxLength: 256, pattern: ^[a-zA-Z0-9_-]{1,256}$

        - `cache_control: optional BetaCacheControlEphemeral or null`

          Create a cache control breakpoint at this content block.

      - `BetaBrowserStateBlockParam object`

        The caller's browser state after a browser toolset member call —
        the full inventory of open tabs, which tab is active, and any side
        effects (tabs opened, download state changes) the call produced.

        At most one per `tool_result`, only on a non-error result answering a
        browser toolset member `tool_use`. The server renders the
        model-visible text from it; the model never sees the raw fields.

        - `type: "browser_state"`

        - `tabs: array of BetaBrowserStateTabEntry`

          All tabs open in the browser after this call — the full inventory, not a delta. May be empty. Whenever non-empty, exactly one entry carries `active: true`.

          maxItems: 100

          - `tab_id: string`

            The caller-assigned identifier for this tab, unique within the inventory.

            minLength: 1, maxLength: 4096, pattern: ^[^\x00-\x1f\x7f-\x9f\u2028\u2029]*$

          - `title: string`

            The title of the page the tab is showing. May be empty.

            maxLength: 4096, pattern: ^[^\x00-\x1f\x7f-\x9f\u2028\u2029]*$

          - `url: string`

            The URL of the page the tab is showing. May be empty.

            maxLength: 4096, pattern: ^[^\x00-\x1f\x7f-\x9f\u2028\u2029]*$

          - `active: optional boolean`

            Whether this tab is the active tab after this call. Whenever `tabs` is non-empty, exactly one entry is marked `active: true`.

        - `cache_control: optional BetaCacheControlEphemeral or null`

          Create a cache control breakpoint at this content block.

        - `state_changes: optional array of BetaBrowserStateChange or null`

          Tabs opened and download state changes during this call. "Nothing to report" is expressed by omitting the field, never by an empty list.

          minItems: 1, maxItems: 200

          - `BetaBrowserStateChangeTabOpened object`

            A tab this call's execution opened that remains open at its end —
            the creation delta of the `tabs` inventory, not an event log.

            Carries only the `tab_id`; the tab's `title` and `url` live on its
            `tabs` entry, which must include the same `tab_id`. A tab opened
            during a failed call gets no deferred `tab_opened`; it simply appears
            in the next result's `tabs` inventory.

            - `type: "tab_opened"`

            - `tab_id: string`

              The `tab_id` of the opened tab, present in `tabs`.

              minLength: 1, maxLength: 4096, pattern: ^[^\x00-\x1f\x7f-\x9f\u2028\u2029]*$

          - `BetaBrowserStateChangeDownloadStarted object`

            A file download that started during this call.

            - `type: "download_started"`

            - `download_id: string`

              The caller-assigned identifier for this download, stable across the state changes reporting it.

              minLength: 1, maxLength: 4096, pattern: ^[^\x00-\x1f\x7f-\x9f\u2028\u2029]*$

            - `url: string`

              The final post-redirect URL the download was served from.

              maxLength: 4096, pattern: ^[^\x00-\x1f\x7f-\x9f\u2028\u2029]*$

          - `BetaBrowserStateChangeDownloadCompleted object`

            A file download that finished during this call, reported with the
            same `download_id` as its `download_started` — or without a prior
            `download_started`, when the download finished during the call that
            started it (at most one state change per `download_id` per result).

            - `type: "download_completed"`

            - `download_id: string`

              The caller-assigned identifier for this download, stable across the state changes reporting it.

              minLength: 1, maxLength: 4096, pattern: ^[^\x00-\x1f\x7f-\x9f\u2028\u2029]*$

            - `url: string`

              The final post-redirect URL the download was served from.

              maxLength: 4096, pattern: ^[^\x00-\x1f\x7f-\x9f\u2028\u2029]*$

            - `path: optional string or null`

              Where the executor saved the file, on the executor's filesystem. Only included when another tool in the same environment can read the file at that path.

              maxLength: 4096, pattern: ^[^\x00-\x1f\x7f-\x9f\u2028\u2029]*$

            - `size_bytes: optional number or null`

              The completed download's size.

              minimum: 0

          - `BetaBrowserStateChangeDownloadFailed object`

            A file download that failed — or was cancelled — during this call.

            - `type: "download_failed"`

            - `download_id: string`

              The caller-assigned identifier for this download, stable across the state changes reporting it.

              minLength: 1, maxLength: 4096, pattern: ^[^\x00-\x1f\x7f-\x9f\u2028\u2029]*$

            - `url: string`

              The final post-redirect URL the download was served from.

              maxLength: 4096, pattern: ^[^\x00-\x1f\x7f-\x9f\u2028\u2029]*$

            - `error: optional string or null`

              The failure or cancellation detail, when known.

              maxLength: 4096, pattern: ^[^\x00-\x1f\x7f-\x9f\u2028\u2029]*$

  - `is_error: optional boolean`

  - `status: optional "running" or "completed" or "failed"`

    The state of the tool call after this result. `running` keeps the call open, so that later `user` messages can send more results for it. `running` works only for a call to a custom tool that the request defines, and only when the model made that call directly, not from code execution. The request must then declare the `wait_20261101` tool. `completed` and `failed` end the call, and `failed` means the same as `is_error: true`. `status` and `is_error` cannot be sent together. Without `status`, the call ends as `failed` if `is_error` is true, and as `completed` otherwise.

    - `"running"`

    - `"completed"`

    - `"failed"`

  - `toolset_name: optional string or null`

    For a toolset member tool_result, the toolset family of the paired tool_use.

    minLength: 1, maxLength: 64, pattern: ^[a-zA-Z0-9_-]+$

### Beta Tool Search Tool BM25 20251119

- `BetaToolSearchToolBM25_20251119 object`

  - `type: "tool_search_tool_bm25_20251119" or "tool_search_tool_bm25"`

    - `"tool_search_tool_bm25_20251119"`

    - `"tool_search_tool_bm25"`

  - `name: "tool_search_tool_bm25"`

    Name of the tool.

    This is how the tool will be called by the model and in `tool_use` blocks.

  - `allowed_callers: optional array of "direct" or "code_execution_20250825" or "code_execution_20260120" or "code_execution_20260521"`

    - `"direct"`

    - `"code_execution_20250825"`

    - `"code_execution_20260120"`

    - `"code_execution_20260521"`

  - `cache_control: optional BetaCacheControlEphemeral or null`

    Create a cache control breakpoint at this content block.

    - `type: "ephemeral"`

    - `ttl: optional "5m" or "1h"`

      The time-to-live for the cache control breakpoint.

      This may be one the following values:

      - `5m`: 5 minutes
      - `1h`: 1 hour

      Defaults to `5m`. See [prompt caching pricing](https://platform.claude.com/docs/en/build-with-claude/prompt-caching?sdk=http) for details.

      - `"5m"`

      - `"1h"`

  - `defer_loading: optional boolean`

    If true, tool will not be included in initial system prompt. Only loaded when returned via tool_reference from tool search.

  - `strict: optional boolean`

    When true, guarantees schema validation on tool names and inputs

### Beta Tool Search Tool Regex 20251119

- `BetaToolSearchToolRegex20251119 object`

  - `type: "tool_search_tool_regex_20251119" or "tool_search_tool_regex"`

    - `"tool_search_tool_regex_20251119"`

    - `"tool_search_tool_regex"`

  - `name: "tool_search_tool_regex"`

    Name of the tool.

    This is how the tool will be called by the model and in `tool_use` blocks.

  - `allowed_callers: optional array of "direct" or "code_execution_20250825" or "code_execution_20260120" or "code_execution_20260521"`

    - `"direct"`

    - `"code_execution_20250825"`

    - `"code_execution_20260120"`

    - `"code_execution_20260521"`

  - `cache_control: optional BetaCacheControlEphemeral or null`

    Create a cache control breakpoint at this content block.

    - `type: "ephemeral"`

    - `ttl: optional "5m" or "1h"`

      The time-to-live for the cache control breakpoint.

      This may be one the following values:

      - `5m`: 5 minutes
      - `1h`: 1 hour

      Defaults to `5m`. See [prompt caching pricing](https://platform.claude.com/docs/en/build-with-claude/prompt-caching?sdk=http) for details.

      - `"5m"`

      - `"1h"`

  - `defer_loading: optional boolean`

    If true, tool will not be included in initial system prompt. Only loaded when returned via tool_reference from tool search.

  - `strict: optional boolean`

    When true, guarantees schema validation on tool names and inputs

### Beta Tool Search Tool Result Block

- `BetaToolSearchToolResultBlock object`

  - `type: "tool_search_tool_result"`

    default: tool_search_tool_result

  - `content: BetaToolSearchToolResultErrorObject or BetaToolSearchToolSearchResultBlock`

    - `BetaToolSearchToolResultErrorObject object`

      - `type: "tool_search_tool_result_error"`

        default: tool_search_tool_result_error

      - `error_code: "invalid_tool_input" or "unavailable" or "too_many_requests" or "execution_time_exceeded"`

        - `"invalid_tool_input"`

        - `"unavailable"`

        - `"too_many_requests"`

        - `"execution_time_exceeded"`

      - `error_message: string or null`

    - `BetaToolSearchToolSearchResultBlock object`

      - `type: "tool_search_tool_search_result"`

        default: tool_search_tool_search_result

      - `tool_references: array of BetaToolReferenceBlock`

        - `type: "tool_reference"`

          default: tool_reference

        - `tool_name: string`

          minLength: 1, maxLength: 256, pattern: ^[a-zA-Z0-9_-]{1,256}$

  - `tool_use_id: string`

    pattern: ^srvtoolu_[a-zA-Z0-9_]+$

### Beta Tool Search Tool Result Block Param

- `BetaToolSearchToolResultBlockParam object`

  - `type: "tool_search_tool_result"`

  - `content: BetaToolSearchToolResultErrorParam or BetaToolSearchToolSearchResultBlockParam`

    - `BetaToolSearchToolResultErrorParam object`

      - `type: "tool_search_tool_result_error"`

      - `error_code: "invalid_tool_input" or "unavailable" or "too_many_requests" or "execution_time_exceeded"`

        - `"invalid_tool_input"`

        - `"unavailable"`

        - `"too_many_requests"`

        - `"execution_time_exceeded"`

      - `error_message: optional string or null`

    - `BetaToolSearchToolSearchResultBlockParam object`

      - `type: "tool_search_tool_search_result"`

      - `tool_references: array of BetaToolReferenceBlockParam`

        - `type: "tool_reference"`

        - `tool_name: string`

          minLength: 1, maxLength: 256, pattern: ^[a-zA-Z0-9_-]{1,256}$

        - `cache_control: optional BetaCacheControlEphemeral or null`

          Create a cache control breakpoint at this content block.

          - `type: "ephemeral"`

          - `ttl: optional "5m" or "1h"`

            The time-to-live for the cache control breakpoint.

            This may be one the following values:

            - `5m`: 5 minutes
            - `1h`: 1 hour

            Defaults to `5m`. See [prompt caching pricing](https://platform.claude.com/docs/en/build-with-claude/prompt-caching?sdk=http) for details.

            - `"5m"`

            - `"1h"`

  - `tool_use_id: string`

    pattern: ^srvtoolu_[a-zA-Z0-9_]+$

  - `cache_control: optional BetaCacheControlEphemeral or null`

    Create a cache control breakpoint at this content block.

### Beta Tool Search Tool Result Error Object

- `BetaToolSearchToolResultErrorObject object`

  - `type: "tool_search_tool_result_error"`

    default: tool_search_tool_result_error

  - `error_code: "invalid_tool_input" or "unavailable" or "too_many_requests" or "execution_time_exceeded"`

    - `"invalid_tool_input"`

    - `"unavailable"`

    - `"too_many_requests"`

    - `"execution_time_exceeded"`

  - `error_message: string or null`

### Beta Tool Search Tool Result Error Param

- `BetaToolSearchToolResultErrorParam object`

  - `type: "tool_search_tool_result_error"`

  - `error_code: "invalid_tool_input" or "unavailable" or "too_many_requests" or "execution_time_exceeded"`

    - `"invalid_tool_input"`

    - `"unavailable"`

    - `"too_many_requests"`

    - `"execution_time_exceeded"`

  - `error_message: optional string or null`

### Beta Tool Search Tool Search Result Block

- `BetaToolSearchToolSearchResultBlock object`

  - `type: "tool_search_tool_search_result"`

    default: tool_search_tool_search_result

  - `tool_references: array of BetaToolReferenceBlock`

    - `type: "tool_reference"`

      default: tool_reference

    - `tool_name: string`

      minLength: 1, maxLength: 256, pattern: ^[a-zA-Z0-9_-]{1,256}$

### Beta Tool Search Tool Search Result Block Param

- `BetaToolSearchToolSearchResultBlockParam object`

  - `type: "tool_search_tool_search_result"`

  - `tool_references: array of BetaToolReferenceBlockParam`

    - `type: "tool_reference"`

    - `tool_name: string`

      minLength: 1, maxLength: 256, pattern: ^[a-zA-Z0-9_-]{1,256}$

    - `cache_control: optional BetaCacheControlEphemeral or null`

      Create a cache control breakpoint at this content block.

      - `type: "ephemeral"`

      - `ttl: optional "5m" or "1h"`

        The time-to-live for the cache control breakpoint.

        This may be one the following values:

        - `5m`: 5 minutes
        - `1h`: 1 hour

        Defaults to `5m`. See [prompt caching pricing](https://platform.claude.com/docs/en/build-with-claude/prompt-caching?sdk=http) for details.

        - `"5m"`

        - `"1h"`

### Beta Tool Text Editor 20241022

- `BetaToolTextEditor20241022 object`

  - `type: "text_editor_20241022"`

  - `name: "str_replace_editor"`

    Name of the tool.

    This is how the tool will be called by the model and in `tool_use` blocks.

  - `allowed_callers: optional array of "direct" or "code_execution_20250825" or "code_execution_20260120" or "code_execution_20260521"`

    - `"direct"`

    - `"code_execution_20250825"`

    - `"code_execution_20260120"`

    - `"code_execution_20260521"`

  - `cache_control: optional BetaCacheControlEphemeral or null`

    Create a cache control breakpoint at this content block.

    - `type: "ephemeral"`

    - `ttl: optional "5m" or "1h"`

      The time-to-live for the cache control breakpoint.

      This may be one the following values:

      - `5m`: 5 minutes
      - `1h`: 1 hour

      Defaults to `5m`. See [prompt caching pricing](https://platform.claude.com/docs/en/build-with-claude/prompt-caching?sdk=http) for details.

      - `"5m"`

      - `"1h"`

  - `defer_loading: optional boolean`

    If true, tool will not be included in initial system prompt. Only loaded when returned via tool_reference from tool search.

  - `input_examples: optional array of map[unknown]`

  - `strict: optional boolean`

    When true, guarantees schema validation on tool names and inputs

### Beta Tool Text Editor 20250124

- `BetaToolTextEditor20250124 object`

  - `type: "text_editor_20250124"`

  - `name: "str_replace_editor"`

    Name of the tool.

    This is how the tool will be called by the model and in `tool_use` blocks.

  - `allowed_callers: optional array of "direct" or "code_execution_20250825" or "code_execution_20260120" or "code_execution_20260521"`

    - `"direct"`

    - `"code_execution_20250825"`

    - `"code_execution_20260120"`

    - `"code_execution_20260521"`

  - `cache_control: optional BetaCacheControlEphemeral or null`

    Create a cache control breakpoint at this content block.

    - `type: "ephemeral"`

    - `ttl: optional "5m" or "1h"`

      The time-to-live for the cache control breakpoint.

      This may be one the following values:

      - `5m`: 5 minutes
      - `1h`: 1 hour

      Defaults to `5m`. See [prompt caching pricing](https://platform.claude.com/docs/en/build-with-claude/prompt-caching?sdk=http) for details.

      - `"5m"`

      - `"1h"`

  - `defer_loading: optional boolean`

    If true, tool will not be included in initial system prompt. Only loaded when returned via tool_reference from tool search.

  - `input_examples: optional array of map[unknown]`

  - `strict: optional boolean`

    When true, guarantees schema validation on tool names and inputs

### Beta Tool Text Editor 20250429

- `BetaToolTextEditor20250429 object`

  - `type: "text_editor_20250429"`

  - `name: "str_replace_based_edit_tool"`

    Name of the tool.

    This is how the tool will be called by the model and in `tool_use` blocks.

  - `allowed_callers: optional array of "direct" or "code_execution_20250825" or "code_execution_20260120" or "code_execution_20260521"`

    - `"direct"`

    - `"code_execution_20250825"`

    - `"code_execution_20260120"`

    - `"code_execution_20260521"`

  - `cache_control: optional BetaCacheControlEphemeral or null`

    Create a cache control breakpoint at this content block.

    - `type: "ephemeral"`

    - `ttl: optional "5m" or "1h"`

      The time-to-live for the cache control breakpoint.

      This may be one the following values:

      - `5m`: 5 minutes
      - `1h`: 1 hour

      Defaults to `5m`. See [prompt caching pricing](https://platform.claude.com/docs/en/build-with-claude/prompt-caching?sdk=http) for details.

      - `"5m"`

      - `"1h"`

  - `defer_loading: optional boolean`

    If true, tool will not be included in initial system prompt. Only loaded when returned via tool_reference from tool search.

  - `input_examples: optional array of map[unknown]`

  - `strict: optional boolean`

    When true, guarantees schema validation on tool names and inputs

### Beta Tool Text Editor 20250728

- `BetaToolTextEditor20250728 object`

  - `type: "text_editor_20250728"`

  - `name: "str_replace_based_edit_tool"`

    Name of the tool.

    This is how the tool will be called by the model and in `tool_use` blocks.

  - `allowed_callers: optional array of "direct" or "code_execution_20250825" or "code_execution_20260120" or "code_execution_20260521"`

    - `"direct"`

    - `"code_execution_20250825"`

    - `"code_execution_20260120"`

    - `"code_execution_20260521"`

  - `cache_control: optional BetaCacheControlEphemeral or null`

    Create a cache control breakpoint at this content block.

    - `type: "ephemeral"`

    - `ttl: optional "5m" or "1h"`

      The time-to-live for the cache control breakpoint.

      This may be one the following values:

      - `5m`: 5 minutes
      - `1h`: 1 hour

      Defaults to `5m`. See [prompt caching pricing](https://platform.claude.com/docs/en/build-with-claude/prompt-caching?sdk=http) for details.

      - `"5m"`

      - `"1h"`

  - `defer_loading: optional boolean`

    If true, tool will not be included in initial system prompt. Only loaded when returned via tool_reference from tool search.

  - `input_examples: optional array of map[unknown]`

  - `max_characters: optional number or null`

    Maximum number of characters to display when viewing a file. If not specified, defaults to displaying the full file.

    minimum: 1

  - `strict: optional boolean`

    When true, guarantees schema validation on tool names and inputs

### Beta Tool Union

- `BetaToolUnion = BetaTool or BetaToolBash20241022 or BetaToolBash20250124 or 26 more`

  - `BetaTool object`

    - `type: optional "custom" or null`

    - `input_schema: object`

      [JSON schema](https://json-schema.org/draft/2020-12) for this tool's input.

      This defines the shape of the `input` that your tool accepts and that the model will produce.

      - `type: "object"`

      - `properties: optional map[unknown] or null`

      - `required: optional array of string or null`

    - `name: string`

      Name of the tool.

      This is how the tool will be called by the model and in `tool_use` blocks.

      minLength: 1, maxLength: 128, pattern: ^[a-zA-Z0-9_-]{1,128}$

    - `allowed_callers: optional array of "direct" or "code_execution_20250825" or "code_execution_20260120" or "code_execution_20260521"`

      - `"direct"`

      - `"code_execution_20250825"`

      - `"code_execution_20260120"`

      - `"code_execution_20260521"`

    - `cache_control: optional BetaCacheControlEphemeral or null`

      Create a cache control breakpoint at this content block.

      - `type: "ephemeral"`

      - `ttl: optional "5m" or "1h"`

        The time-to-live for the cache control breakpoint.

        This may be one the following values:

        - `5m`: 5 minutes
        - `1h`: 1 hour

        Defaults to `5m`. See [prompt caching pricing](https://platform.claude.com/docs/en/build-with-claude/prompt-caching?sdk=http) for details.

        - `"5m"`

        - `"1h"`

    - `defer_loading: optional boolean`

      If true, tool will not be included in initial system prompt. Only loaded when returned via tool_reference from tool search.

    - `description: optional string`

      Description of what this tool does.

      Tool descriptions should be as detailed as possible. The more information that the model has about what the tool is and how to use it, the better it will perform. You can use natural language descriptions to reinforce important aspects of the tool input JSON schema.

    - `eager_input_streaming: optional boolean or null`

      Enable eager input streaming for this tool. When true, tool input parameters will be streamed incrementally as they are generated, and types will be inferred on-the-fly rather than buffering the full JSON output. When false, streaming is disabled for this tool even if the fine-grained-tool-streaming beta is active. When null (default), uses the default behavior based on beta headers.

    - `input_examples: optional array of map[unknown]`

    - `strict: optional boolean`

      When true, guarantees schema validation on tool names and inputs

  - `BetaToolBash20241022 object`

    - `type: "bash_20241022"`

    - `name: "bash"`

      Name of the tool.

      This is how the tool will be called by the model and in `tool_use` blocks.

    - `allowed_callers: optional array of "direct" or "code_execution_20250825" or "code_execution_20260120" or "code_execution_20260521"`

      - `"direct"`

      - `"code_execution_20250825"`

      - `"code_execution_20260120"`

      - `"code_execution_20260521"`

    - `cache_control: optional BetaCacheControlEphemeral or null`

      Create a cache control breakpoint at this content block.

    - `defer_loading: optional boolean`

      If true, tool will not be included in initial system prompt. Only loaded when returned via tool_reference from tool search.

    - `input_examples: optional array of map[unknown]`

    - `strict: optional boolean`

      When true, guarantees schema validation on tool names and inputs

  - `BetaToolBash20250124 object`

    - `type: "bash_20250124"`

    - `name: "bash"`

      Name of the tool.

      This is how the tool will be called by the model and in `tool_use` blocks.

    - `allowed_callers: optional array of "direct" or "code_execution_20250825" or "code_execution_20260120" or "code_execution_20260521"`

      - `"direct"`

      - `"code_execution_20250825"`

      - `"code_execution_20260120"`

      - `"code_execution_20260521"`

    - `cache_control: optional BetaCacheControlEphemeral or null`

      Create a cache control breakpoint at this content block.

    - `defer_loading: optional boolean`

      If true, tool will not be included in initial system prompt. Only loaded when returned via tool_reference from tool search.

    - `input_examples: optional array of map[unknown]`

    - `strict: optional boolean`

      When true, guarantees schema validation on tool names and inputs

  - `BetaCodeExecutionTool20250522 object`

    - `type: "code_execution_20250522"`

    - `name: "code_execution"`

      Name of the tool.

      This is how the tool will be called by the model and in `tool_use` blocks.

    - `allowed_callers: optional array of "direct" or "code_execution_20250825" or "code_execution_20260120" or "code_execution_20260521"`

      - `"direct"`

      - `"code_execution_20250825"`

      - `"code_execution_20260120"`

      - `"code_execution_20260521"`

    - `cache_control: optional BetaCacheControlEphemeral or null`

      Create a cache control breakpoint at this content block.

    - `defer_loading: optional boolean`

      If true, tool will not be included in initial system prompt. Only loaded when returned via tool_reference from tool search.

    - `strict: optional boolean`

      When true, guarantees schema validation on tool names and inputs

  - `BetaCodeExecutionTool20250825 object`

    - `type: "code_execution_20250825"`

    - `name: "code_execution"`

      Name of the tool.

      This is how the tool will be called by the model and in `tool_use` blocks.

    - `allowed_callers: optional array of "direct" or "code_execution_20250825" or "code_execution_20260120" or "code_execution_20260521"`

      - `"direct"`

      - `"code_execution_20250825"`

      - `"code_execution_20260120"`

      - `"code_execution_20260521"`

    - `cache_control: optional BetaCacheControlEphemeral or null`

      Create a cache control breakpoint at this content block.

    - `defer_loading: optional boolean`

      If true, tool will not be included in initial system prompt. Only loaded when returned via tool_reference from tool search.

    - `strict: optional boolean`

      When true, guarantees schema validation on tool names and inputs

  - `BetaCodeExecutionTool20260120 object`

    A `tools` entry for the code execution tool, version `code_execution_20260120`. It adds REPL state persistence to version `code_execution_20250825`.

    REPL state persistence applies with programmatic tool calling. With it, the Python interpreter state, such as variable bindings, persists across requests that reuse the container.

    See the [code execution tool guide](https://platform.claude.com/docs/en/agents-and-tools/tool-use/code-execution-tool?sdk=http#tool-versions) to learn what each tool version adds.

    - `type: "code_execution_20260120"`

    - `name: "code_execution"`

      Name of the tool.

      This is how the tool will be called by the model and in `tool_use` blocks.

    - `allowed_callers: optional array of "direct" or "code_execution_20250825" or "code_execution_20260120" or "code_execution_20260521"`

      - `"direct"`

      - `"code_execution_20250825"`

      - `"code_execution_20260120"`

      - `"code_execution_20260521"`

    - `cache_control: optional BetaCacheControlEphemeral or null`

      Create a cache control breakpoint at this content block.

    - `defer_loading: optional boolean`

      If true, tool will not be included in initial system prompt. Only loaded when returned via tool_reference from tool search.

    - `strict: optional boolean`

      When true, guarantees schema validation on tool names and inputs

  - `BetaCodeExecutionTool20260521 object`

    Code execution tool with REPL state persistence.

    - `type: "code_execution_20260521"`

    - `name: "code_execution"`

      Name of the tool.

      This is how the tool will be called by the model and in `tool_use` blocks.

    - `allowed_callers: optional array of "direct" or "code_execution_20250825" or "code_execution_20260120" or "code_execution_20260521"`

      - `"direct"`

      - `"code_execution_20250825"`

      - `"code_execution_20260120"`

      - `"code_execution_20260521"`

    - `cache_control: optional BetaCacheControlEphemeral or null`

      Create a cache control breakpoint at this content block.

    - `defer_loading: optional boolean`

      If true, tool will not be included in initial system prompt. Only loaded when returned via tool_reference from tool search.

    - `strict: optional boolean`

      When true, guarantees schema validation on tool names and inputs

  - `BetaBrowserToolset20260801 object`

    The browser toolset: a single `tools[]` entry (carrying no
    `name`) that declares the browser tool family. The model is served
    the family's tool with any members disabled via `configs` removed
    from its schema.

    - `type: "browser_toolset_20260801"`

    - `cache_control: optional BetaCacheControlEphemeral or null`

      Create a cache control breakpoint at this content block.

    - `configs: optional BetaBrowserToolsetConfigs or null`

      Sparse per-member overrides, keyed by member name. Absent, null, and {} are equivalent; a member's defaults apply wherever its key is absent.

      - `type: optional BetaBrowserTypeConfig or null`

        `type`'s config overrides.

        - `defer_loading: optional boolean or null`

          Defer loading for this member. Must resolve to the same value on every enabled member of the toolset.

        - `enabled: optional boolean or null`

          Whether this member is offered to the model. Default is per member, per the toolset's documentation. A member whose enabled resolves false is withheld from the served schema.

      - `close_tab: optional BetaBrowserCloseTabConfig or null`

        `close_tab`'s config overrides.

        - `defer_loading: optional boolean or null`

          Defer loading for this member. Must resolve to the same value on every enabled member of the toolset.

        - `enabled: optional boolean or null`

          Whether this member is offered to the model. Default is per member, per the toolset's documentation. A member whose enabled resolves false is withheld from the served schema.

      - `double_click: optional BetaBrowserDoubleClickConfig or null`

        `double_click`'s config overrides.

        - `defer_loading: optional boolean or null`

          Defer loading for this member. Must resolve to the same value on every enabled member of the toolset.

        - `enabled: optional boolean or null`

          Whether this member is offered to the model. Default is per member, per the toolset's documentation. A member whose enabled resolves false is withheld from the served schema.

      - `file_upload: optional BetaBrowserFileUploadConfig or null`

        `file_upload`'s config overrides.

        - `defer_loading: optional boolean or null`

          Defer loading for this member. Must resolve to the same value on every enabled member of the toolset.

        - `enabled: optional boolean or null`

          Whether this member is offered to the model. Default is per member, per the toolset's documentation. A member whose enabled resolves false is withheld from the served schema.

      - `find: optional BetaBrowserFindConfig or null`

        `find`'s config overrides.

        - `defer_loading: optional boolean or null`

          Defer loading for this member. Must resolve to the same value on every enabled member of the toolset.

        - `enabled: optional boolean or null`

          Whether this member is offered to the model. Default is per member, per the toolset's documentation. A member whose enabled resolves false is withheld from the served schema.

      - `form_input: optional BetaBrowserFormInputConfig or null`

        `form_input`'s config overrides.

        - `defer_loading: optional boolean or null`

          Defer loading for this member. Must resolve to the same value on every enabled member of the toolset.

        - `enabled: optional boolean or null`

          Whether this member is offered to the model. Default is per member, per the toolset's documentation. A member whose enabled resolves false is withheld from the served schema.

      - `get_page_text: optional BetaBrowserGetPageTextConfig or null`

        `get_page_text`'s config overrides.

        - `defer_loading: optional boolean or null`

          Defer loading for this member. Must resolve to the same value on every enabled member of the toolset.

        - `enabled: optional boolean or null`

          Whether this member is offered to the model. Default is per member, per the toolset's documentation. A member whose enabled resolves false is withheld from the served schema.

      - `hold_key: optional BetaBrowserHoldKeyConfig or null`

        `hold_key`'s config overrides.

        - `defer_loading: optional boolean or null`

          Defer loading for this member. Must resolve to the same value on every enabled member of the toolset.

        - `enabled: optional boolean or null`

          Whether this member is offered to the model. Default is per member, per the toolset's documentation. A member whose enabled resolves false is withheld from the served schema.

      - `hover: optional BetaBrowserHoverConfig or null`

        `hover`'s config overrides.

        - `defer_loading: optional boolean or null`

          Defer loading for this member. Must resolve to the same value on every enabled member of the toolset.

        - `enabled: optional boolean or null`

          Whether this member is offered to the model. Default is per member, per the toolset's documentation. A member whose enabled resolves false is withheld from the served schema.

      - `javascript_exec: optional BetaBrowserJavaScriptExecConfig or null`

        `javascript_exec`'s config overrides.

        - `defer_loading: optional boolean or null`

          Defer loading for this member. Must resolve to the same value on every enabled member of the toolset.

        - `enabled: optional boolean or null`

          Whether this member is offered to the model. Default is per member, per the toolset's documentation. A member whose enabled resolves false is withheld from the served schema.

      - `key: optional BetaBrowserKeyConfig or null`

        `key`'s config overrides.

        - `defer_loading: optional boolean or null`

          Defer loading for this member. Must resolve to the same value on every enabled member of the toolset.

        - `enabled: optional boolean or null`

          Whether this member is offered to the model. Default is per member, per the toolset's documentation. A member whose enabled resolves false is withheld from the served schema.

      - `left_click: optional BetaBrowserLeftClickConfig or null`

        `left_click`'s config overrides.

        - `defer_loading: optional boolean or null`

          Defer loading for this member. Must resolve to the same value on every enabled member of the toolset.

        - `enabled: optional boolean or null`

          Whether this member is offered to the model. Default is per member, per the toolset's documentation. A member whose enabled resolves false is withheld from the served schema.

      - `left_click_drag: optional BetaBrowserLeftClickDragConfig or null`

        `left_click_drag`'s config overrides.

        - `defer_loading: optional boolean or null`

          Defer loading for this member. Must resolve to the same value on every enabled member of the toolset.

        - `enabled: optional boolean or null`

          Whether this member is offered to the model. Default is per member, per the toolset's documentation. A member whose enabled resolves false is withheld from the served schema.

      - `left_mouse_down: optional BetaBrowserLeftMouseDownConfig or null`

        `left_mouse_down`'s config overrides.

        - `defer_loading: optional boolean or null`

          Defer loading for this member. Must resolve to the same value on every enabled member of the toolset.

        - `enabled: optional boolean or null`

          Whether this member is offered to the model. Default is per member, per the toolset's documentation. A member whose enabled resolves false is withheld from the served schema.

      - `left_mouse_up: optional BetaBrowserLeftMouseUpConfig or null`

        `left_mouse_up`'s config overrides.

        - `defer_loading: optional boolean or null`

          Defer loading for this member. Must resolve to the same value on every enabled member of the toolset.

        - `enabled: optional boolean or null`

          Whether this member is offered to the model. Default is per member, per the toolset's documentation. A member whose enabled resolves false is withheld from the served schema.

      - `list_tabs: optional BetaBrowserListTabsConfig or null`

        `list_tabs`'s config overrides.

        - `defer_loading: optional boolean or null`

          Defer loading for this member. Must resolve to the same value on every enabled member of the toolset.

        - `enabled: optional boolean or null`

          Whether this member is offered to the model. Default is per member, per the toolset's documentation. A member whose enabled resolves false is withheld from the served schema.

      - `middle_click: optional BetaBrowserMiddleClickConfig or null`

        `middle_click`'s config overrides.

        - `defer_loading: optional boolean or null`

          Defer loading for this member. Must resolve to the same value on every enabled member of the toolset.

        - `enabled: optional boolean or null`

          Whether this member is offered to the model. Default is per member, per the toolset's documentation. A member whose enabled resolves false is withheld from the served schema.

      - `mouse_move: optional BetaBrowserMouseMoveConfig or null`

        `mouse_move`'s config overrides.

        - `defer_loading: optional boolean or null`

          Defer loading for this member. Must resolve to the same value on every enabled member of the toolset.

        - `enabled: optional boolean or null`

          Whether this member is offered to the model. Default is per member, per the toolset's documentation. A member whose enabled resolves false is withheld from the served schema.

      - `navigate: optional BetaBrowserNavigateConfig or null`

        `navigate`'s config overrides.

        - `defer_loading: optional boolean or null`

          Defer loading for this member. Must resolve to the same value on every enabled member of the toolset.

        - `enabled: optional boolean or null`

          Whether this member is offered to the model. Default is per member, per the toolset's documentation. A member whose enabled resolves false is withheld from the served schema.

      - `new_tab: optional BetaBrowserNewTabConfig or null`

        `new_tab`'s config overrides.

        - `defer_loading: optional boolean or null`

          Defer loading for this member. Must resolve to the same value on every enabled member of the toolset.

        - `enabled: optional boolean or null`

          Whether this member is offered to the model. Default is per member, per the toolset's documentation. A member whose enabled resolves false is withheld from the served schema.

      - `read_console: optional BetaBrowserReadConsoleConfig or null`

        `read_console`'s config overrides.

        - `defer_loading: optional boolean or null`

          Defer loading for this member. Must resolve to the same value on every enabled member of the toolset.

        - `enabled: optional boolean or null`

          Whether this member is offered to the model. Default is per member, per the toolset's documentation. A member whose enabled resolves false is withheld from the served schema.

      - `read_network: optional BetaBrowserReadNetworkConfig or null`

        `read_network`'s config overrides.

        - `defer_loading: optional boolean or null`

          Defer loading for this member. Must resolve to the same value on every enabled member of the toolset.

        - `enabled: optional boolean or null`

          Whether this member is offered to the model. Default is per member, per the toolset's documentation. A member whose enabled resolves false is withheld from the served schema.

      - `read_page: optional BetaBrowserReadPageConfig or null`

        `read_page`'s config overrides.

        - `defer_loading: optional boolean or null`

          Defer loading for this member. Must resolve to the same value on every enabled member of the toolset.

        - `enabled: optional boolean or null`

          Whether this member is offered to the model. Default is per member, per the toolset's documentation. A member whose enabled resolves false is withheld from the served schema.

      - `right_click: optional BetaBrowserRightClickConfig or null`

        `right_click`'s config overrides.

        - `defer_loading: optional boolean or null`

          Defer loading for this member. Must resolve to the same value on every enabled member of the toolset.

        - `enabled: optional boolean or null`

          Whether this member is offered to the model. Default is per member, per the toolset's documentation. A member whose enabled resolves false is withheld from the served schema.

      - `screenshot: optional BetaBrowserScreenshotConfig or null`

        `screenshot`'s config overrides.

        - `defer_loading: optional boolean or null`

          Defer loading for this member. Must resolve to the same value on every enabled member of the toolset.

        - `enabled: optional boolean or null`

          Whether this member is offered to the model. Default is per member, per the toolset's documentation. A member whose enabled resolves false is withheld from the served schema.

      - `scroll: optional BetaBrowserScrollConfig or null`

        `scroll`'s config overrides.

        - `defer_loading: optional boolean or null`

          Defer loading for this member. Must resolve to the same value on every enabled member of the toolset.

        - `enabled: optional boolean or null`

          Whether this member is offered to the model. Default is per member, per the toolset's documentation. A member whose enabled resolves false is withheld from the served schema.

      - `scroll_to: optional BetaBrowserScrollToConfig or null`

        `scroll_to`'s config overrides.

        - `defer_loading: optional boolean or null`

          Defer loading for this member. Must resolve to the same value on every enabled member of the toolset.

        - `enabled: optional boolean or null`

          Whether this member is offered to the model. Default is per member, per the toolset's documentation. A member whose enabled resolves false is withheld from the served schema.

      - `switch_tab: optional BetaBrowserSwitchTabConfig or null`

        `switch_tab`'s config overrides.

        - `defer_loading: optional boolean or null`

          Defer loading for this member. Must resolve to the same value on every enabled member of the toolset.

        - `enabled: optional boolean or null`

          Whether this member is offered to the model. Default is per member, per the toolset's documentation. A member whose enabled resolves false is withheld from the served schema.

      - `triple_click: optional BetaBrowserTripleClickConfig or null`

        `triple_click`'s config overrides.

        - `defer_loading: optional boolean or null`

          Defer loading for this member. Must resolve to the same value on every enabled member of the toolset.

        - `enabled: optional boolean or null`

          Whether this member is offered to the model. Default is per member, per the toolset's documentation. A member whose enabled resolves false is withheld from the served schema.

      - `wait: optional BetaBrowserWaitConfig or null`

        `wait`'s config overrides.

        - `defer_loading: optional boolean or null`

          Defer loading for this member. Must resolve to the same value on every enabled member of the toolset.

        - `enabled: optional boolean or null`

          Whether this member is offered to the model. Default is per member, per the toolset's documentation. A member whose enabled resolves false is withheld from the served schema.

      - `zoom: optional BetaBrowserZoomConfig or null`

        `zoom`'s config overrides.

        - `defer_loading: optional boolean or null`

          Defer loading for this member. Must resolve to the same value on every enabled member of the toolset.

        - `enabled: optional boolean or null`

          Whether this member is offered to the model. Default is per member, per the toolset's documentation. A member whose enabled resolves false is withheld from the served schema.

  - `BetaToolComputerUse20241022 object`

    - `type: "computer_20241022"`

    - `display_height_px: number`

      The height of the display in pixels.

      minimum: 1

    - `display_width_px: number`

      The width of the display in pixels.

      minimum: 1

    - `name: "computer"`

      Name of the tool.

      This is how the tool will be called by the model and in `tool_use` blocks.

    - `allowed_callers: optional array of "direct" or "code_execution_20250825" or "code_execution_20260120" or "code_execution_20260521"`

      - `"direct"`

      - `"code_execution_20250825"`

      - `"code_execution_20260120"`

      - `"code_execution_20260521"`

    - `cache_control: optional BetaCacheControlEphemeral or null`

      Create a cache control breakpoint at this content block.

    - `defer_loading: optional boolean`

      If true, tool will not be included in initial system prompt. Only loaded when returned via tool_reference from tool search.

    - `display_number: optional number or null`

      The X11 display number (e.g. 0, 1) for the display.

      minimum: 0

    - `input_examples: optional array of map[unknown]`

    - `strict: optional boolean`

      When true, guarantees schema validation on tool names and inputs

  - `BetaMemoryTool20250818 object`

    - `type: "memory_20250818"`

    - `name: "memory"`

      Name of the tool.

      This is how the tool will be called by the model and in `tool_use` blocks.

    - `allowed_callers: optional array of "direct" or "code_execution_20250825" or "code_execution_20260120" or "code_execution_20260521"`

      - `"direct"`

      - `"code_execution_20250825"`

      - `"code_execution_20260120"`

      - `"code_execution_20260521"`

    - `cache_control: optional BetaCacheControlEphemeral or null`

      Create a cache control breakpoint at this content block.

    - `defer_loading: optional boolean`

      If true, tool will not be included in initial system prompt. Only loaded when returned via tool_reference from tool search.

    - `input_examples: optional array of map[unknown]`

    - `strict: optional boolean`

      When true, guarantees schema validation on tool names and inputs

  - `BetaToolComputerUse20250124 object`

    - `type: "computer_20250124"`

    - `display_height_px: number`

      The height of the display in pixels.

      minimum: 1

    - `display_width_px: number`

      The width of the display in pixels.

      minimum: 1

    - `name: "computer"`

      Name of the tool.

      This is how the tool will be called by the model and in `tool_use` blocks.

    - `allowed_callers: optional array of "direct" or "code_execution_20250825" or "code_execution_20260120" or "code_execution_20260521"`

      - `"direct"`

      - `"code_execution_20250825"`

      - `"code_execution_20260120"`

      - `"code_execution_20260521"`

    - `cache_control: optional BetaCacheControlEphemeral or null`

      Create a cache control breakpoint at this content block.

    - `defer_loading: optional boolean`

      If true, tool will not be included in initial system prompt. Only loaded when returned via tool_reference from tool search.

    - `display_number: optional number or null`

      The X11 display number (e.g. 0, 1) for the display.

      minimum: 0

    - `input_examples: optional array of map[unknown]`

    - `strict: optional boolean`

      When true, guarantees schema validation on tool names and inputs

  - `BetaToolTextEditor20241022 object`

    - `type: "text_editor_20241022"`

    - `name: "str_replace_editor"`

      Name of the tool.

      This is how the tool will be called by the model and in `tool_use` blocks.

    - `allowed_callers: optional array of "direct" or "code_execution_20250825" or "code_execution_20260120" or "code_execution_20260521"`

      - `"direct"`

      - `"code_execution_20250825"`

      - `"code_execution_20260120"`

      - `"code_execution_20260521"`

    - `cache_control: optional BetaCacheControlEphemeral or null`

      Create a cache control breakpoint at this content block.

    - `defer_loading: optional boolean`

      If true, tool will not be included in initial system prompt. Only loaded when returned via tool_reference from tool search.

    - `input_examples: optional array of map[unknown]`

    - `strict: optional boolean`

      When true, guarantees schema validation on tool names and inputs

  - `BetaToolComputerUse20251124 object`

    - `type: "computer_20251124"`

    - `display_height_px: number`

      The height of the display in pixels.

      minimum: 1

    - `display_width_px: number`

      The width of the display in pixels.

      minimum: 1

    - `name: "computer"`

      Name of the tool.

      This is how the tool will be called by the model and in `tool_use` blocks.

    - `allowed_callers: optional array of "direct" or "code_execution_20250825" or "code_execution_20260120" or "code_execution_20260521"`

      - `"direct"`

      - `"code_execution_20250825"`

      - `"code_execution_20260120"`

      - `"code_execution_20260521"`

    - `cache_control: optional BetaCacheControlEphemeral or null`

      Create a cache control breakpoint at this content block.

    - `defer_loading: optional boolean`

      If true, tool will not be included in initial system prompt. Only loaded when returned via tool_reference from tool search.

    - `display_number: optional number or null`

      The X11 display number (e.g. 0, 1) for the display.

      minimum: 0

    - `enable_zoom: optional boolean`

      Whether to enable an action to take a zoomed-in screenshot of the screen.

    - `input_examples: optional array of map[unknown]`

    - `strict: optional boolean`

      When true, guarantees schema validation on tool names and inputs

  - `BetaComputerToolset20260801 object`

    The computer toolset: a single `tools[]` entry (carrying no
    `name`) that declares the computer tool family. The model is
    served the family's tool with any members disabled via `configs`
    removed from its schema. Every member is enabled by default, zoom
    included. The single-tool options `display_number` and
    `enable_zoom` are not fields of a toolset entry — it carries only
    `type`, `configs`, and `cache_control`; zoom is controlled
    via `configs.zoom.enabled`.

    - `type: "computer_toolset_20260801"`

    - `cache_control: optional BetaCacheControlEphemeral or null`

      Create a cache control breakpoint at this content block.

    - `configs: optional BetaComputerToolsetConfigs or null`

      Sparse per-member overrides, keyed by member name. Absent, null, and {} are equivalent; a member's defaults apply wherever its key is absent.

      - `type: optional BetaComputerTypeConfig or null`

        `type`'s config overrides.

        - `defer_loading: optional boolean or null`

          Defer loading for this member. Must resolve to the same value on every enabled member of the toolset.

        - `enabled: optional boolean or null`

          Whether this member is offered to the model. Default is per member, per the toolset's documentation. A member whose enabled resolves false is withheld from the served schema.

      - `cursor_position: optional BetaComputerCursorPositionConfig or null`

        `cursor_position`'s config overrides.

        - `defer_loading: optional boolean or null`

          Defer loading for this member. Must resolve to the same value on every enabled member of the toolset.

        - `enabled: optional boolean or null`

          Whether this member is offered to the model. Default is per member, per the toolset's documentation. A member whose enabled resolves false is withheld from the served schema.

      - `double_click: optional BetaComputerDoubleClickConfig or null`

        `double_click`'s config overrides.

        - `defer_loading: optional boolean or null`

          Defer loading for this member. Must resolve to the same value on every enabled member of the toolset.

        - `enabled: optional boolean or null`

          Whether this member is offered to the model. Default is per member, per the toolset's documentation. A member whose enabled resolves false is withheld from the served schema.

      - `hold_key: optional BetaComputerHoldKeyConfig or null`

        `hold_key`'s config overrides.

        - `defer_loading: optional boolean or null`

          Defer loading for this member. Must resolve to the same value on every enabled member of the toolset.

        - `enabled: optional boolean or null`

          Whether this member is offered to the model. Default is per member, per the toolset's documentation. A member whose enabled resolves false is withheld from the served schema.

      - `key: optional BetaComputerKeyConfig or null`

        `key`'s config overrides.

        - `defer_loading: optional boolean or null`

          Defer loading for this member. Must resolve to the same value on every enabled member of the toolset.

        - `enabled: optional boolean or null`

          Whether this member is offered to the model. Default is per member, per the toolset's documentation. A member whose enabled resolves false is withheld from the served schema.

      - `left_click: optional BetaComputerLeftClickConfig or null`

        `left_click`'s config overrides.

        - `defer_loading: optional boolean or null`

          Defer loading for this member. Must resolve to the same value on every enabled member of the toolset.

        - `enabled: optional boolean or null`

          Whether this member is offered to the model. Default is per member, per the toolset's documentation. A member whose enabled resolves false is withheld from the served schema.

      - `left_click_drag: optional BetaComputerLeftClickDragConfig or null`

        `left_click_drag`'s config overrides.

        - `defer_loading: optional boolean or null`

          Defer loading for this member. Must resolve to the same value on every enabled member of the toolset.

        - `enabled: optional boolean or null`

          Whether this member is offered to the model. Default is per member, per the toolset's documentation. A member whose enabled resolves false is withheld from the served schema.

      - `left_mouse_down: optional BetaComputerLeftMouseDownConfig or null`

        `left_mouse_down`'s config overrides.

        - `defer_loading: optional boolean or null`

          Defer loading for this member. Must resolve to the same value on every enabled member of the toolset.

        - `enabled: optional boolean or null`

          Whether this member is offered to the model. Default is per member, per the toolset's documentation. A member whose enabled resolves false is withheld from the served schema.

      - `left_mouse_up: optional BetaComputerLeftMouseUpConfig or null`

        `left_mouse_up`'s config overrides.

        - `defer_loading: optional boolean or null`

          Defer loading for this member. Must resolve to the same value on every enabled member of the toolset.

        - `enabled: optional boolean or null`

          Whether this member is offered to the model. Default is per member, per the toolset's documentation. A member whose enabled resolves false is withheld from the served schema.

      - `middle_click: optional BetaComputerMiddleClickConfig or null`

        `middle_click`'s config overrides.

        - `defer_loading: optional boolean or null`

          Defer loading for this member. Must resolve to the same value on every enabled member of the toolset.

        - `enabled: optional boolean or null`

          Whether this member is offered to the model. Default is per member, per the toolset's documentation. A member whose enabled resolves false is withheld from the served schema.

      - `mouse_move: optional BetaComputerMouseMoveConfig or null`

        `mouse_move`'s config overrides.

        - `defer_loading: optional boolean or null`

          Defer loading for this member. Must resolve to the same value on every enabled member of the toolset.

        - `enabled: optional boolean or null`

          Whether this member is offered to the model. Default is per member, per the toolset's documentation. A member whose enabled resolves false is withheld from the served schema.

      - `right_click: optional BetaComputerRightClickConfig or null`

        `right_click`'s config overrides.

        - `defer_loading: optional boolean or null`

          Defer loading for this member. Must resolve to the same value on every enabled member of the toolset.

        - `enabled: optional boolean or null`

          Whether this member is offered to the model. Default is per member, per the toolset's documentation. A member whose enabled resolves false is withheld from the served schema.

      - `screenshot: optional BetaComputerScreenshotConfig or null`

        `screenshot`'s config overrides.

        - `defer_loading: optional boolean or null`

          Defer loading for this member. Must resolve to the same value on every enabled member of the toolset.

        - `enabled: optional boolean or null`

          Whether this member is offered to the model. Default is per member, per the toolset's documentation. A member whose enabled resolves false is withheld from the served schema.

      - `scroll: optional BetaComputerScrollConfig or null`

        `scroll`'s config overrides.

        - `defer_loading: optional boolean or null`

          Defer loading for this member. Must resolve to the same value on every enabled member of the toolset.

        - `enabled: optional boolean or null`

          Whether this member is offered to the model. Default is per member, per the toolset's documentation. A member whose enabled resolves false is withheld from the served schema.

      - `triple_click: optional BetaComputerTripleClickConfig or null`

        `triple_click`'s config overrides.

        - `defer_loading: optional boolean or null`

          Defer loading for this member. Must resolve to the same value on every enabled member of the toolset.

        - `enabled: optional boolean or null`

          Whether this member is offered to the model. Default is per member, per the toolset's documentation. A member whose enabled resolves false is withheld from the served schema.

      - `wait: optional BetaComputerWaitConfig or null`

        `wait`'s config overrides.

        - `defer_loading: optional boolean or null`

          Defer loading for this member. Must resolve to the same value on every enabled member of the toolset.

        - `enabled: optional boolean or null`

          Whether this member is offered to the model. Default is per member, per the toolset's documentation. A member whose enabled resolves false is withheld from the served schema.

      - `zoom: optional BetaComputerZoomConfig or null`

        `zoom`'s config overrides.

        - `defer_loading: optional boolean or null`

          Defer loading for this member. Must resolve to the same value on every enabled member of the toolset.

        - `enabled: optional boolean or null`

          Whether this member is offered to the model. Default is per member, per the toolset's documentation. A member whose enabled resolves false is withheld from the served schema.

  - `BetaToolTextEditor20250124 object`

    - `type: "text_editor_20250124"`

    - `name: "str_replace_editor"`

      Name of the tool.

      This is how the tool will be called by the model and in `tool_use` blocks.

    - `allowed_callers: optional array of "direct" or "code_execution_20250825" or "code_execution_20260120" or "code_execution_20260521"`

      - `"direct"`

      - `"code_execution_20250825"`

      - `"code_execution_20260120"`

      - `"code_execution_20260521"`

    - `cache_control: optional BetaCacheControlEphemeral or null`

      Create a cache control breakpoint at this content block.

    - `defer_loading: optional boolean`

      If true, tool will not be included in initial system prompt. Only loaded when returned via tool_reference from tool search.

    - `input_examples: optional array of map[unknown]`

    - `strict: optional boolean`

      When true, guarantees schema validation on tool names and inputs

  - `BetaToolTextEditor20250429 object`

    - `type: "text_editor_20250429"`

    - `name: "str_replace_based_edit_tool"`

      Name of the tool.

      This is how the tool will be called by the model and in `tool_use` blocks.

    - `allowed_callers: optional array of "direct" or "code_execution_20250825" or "code_execution_20260120" or "code_execution_20260521"`

      - `"direct"`

      - `"code_execution_20250825"`

      - `"code_execution_20260120"`

      - `"code_execution_20260521"`

    - `cache_control: optional BetaCacheControlEphemeral or null`

      Create a cache control breakpoint at this content block.

    - `defer_loading: optional boolean`

      If true, tool will not be included in initial system prompt. Only loaded when returned via tool_reference from tool search.

    - `input_examples: optional array of map[unknown]`

    - `strict: optional boolean`

      When true, guarantees schema validation on tool names and inputs

  - `BetaToolTextEditor20250728 object`

    - `type: "text_editor_20250728"`

    - `name: "str_replace_based_edit_tool"`

      Name of the tool.

      This is how the tool will be called by the model and in `tool_use` blocks.

    - `allowed_callers: optional array of "direct" or "code_execution_20250825" or "code_execution_20260120" or "code_execution_20260521"`

      - `"direct"`

      - `"code_execution_20250825"`

      - `"code_execution_20260120"`

      - `"code_execution_20260521"`

    - `cache_control: optional BetaCacheControlEphemeral or null`

      Create a cache control breakpoint at this content block.

    - `defer_loading: optional boolean`

      If true, tool will not be included in initial system prompt. Only loaded when returned via tool_reference from tool search.

    - `input_examples: optional array of map[unknown]`

    - `max_characters: optional number or null`

      Maximum number of characters to display when viewing a file. If not specified, defaults to displaying the full file.

      minimum: 1

    - `strict: optional boolean`

      When true, guarantees schema validation on tool names and inputs

  - `BetaWebSearchTool20250305 object`

    - `type: "web_search_20250305"`

    - `name: "web_search"`

      Name of the tool.

      This is how the tool will be called by the model and in `tool_use` blocks.

    - `allowed_callers: optional array of "direct" or "code_execution_20250825" or "code_execution_20260120" or "code_execution_20260521"`

      - `"direct"`

      - `"code_execution_20250825"`

      - `"code_execution_20260120"`

      - `"code_execution_20260521"`

    - `allowed_domains: optional array of string or null`

      If provided, only these domains will be included in results. Cannot be used alongside `blocked_domains`.

    - `blocked_domains: optional array of string or null`

      If provided, these domains will never appear in results. Cannot be used alongside `allowed_domains`.

    - `cache_control: optional BetaCacheControlEphemeral or null`

      Create a cache control breakpoint at this content block.

    - `defer_loading: optional boolean`

      If true, tool will not be included in initial system prompt. Only loaded when returned via tool_reference from tool search.

    - `max_uses: optional number or null`

      Maximum number of times the tool can be used in the API request.

      minimum: 1

    - `strict: optional boolean`

      When true, guarantees schema validation on tool names and inputs

    - `user_location: optional BetaUserLocation or null`

      Parameters for the user's location. Used to provide more relevant search results.

      - `type: "approximate"`

      - `city: optional string or null`

        The city of the user.

        minLength: 1, maxLength: 255

      - `country: optional string or null`

        The two letter [ISO country code](https://en.wikipedia.org/wiki/ISO_3166-1_alpha-2) of the user.

        minLength: 2, maxLength: 2

      - `region: optional string or null`

        The region of the user.

        minLength: 1, maxLength: 255

      - `timezone: optional string or null`

        The [IANA timezone](https://nodatime.org/TimeZones) of the user.

        minLength: 1, maxLength: 255

  - `BetaWebFetchTool20250910 object`

    - `type: "web_fetch_20250910"`

    - `name: "web_fetch"`

      Name of the tool.

      This is how the tool will be called by the model and in `tool_use` blocks.

    - `allowed_callers: optional array of "direct" or "code_execution_20250825" or "code_execution_20260120" or "code_execution_20260521"`

      - `"direct"`

      - `"code_execution_20250825"`

      - `"code_execution_20260120"`

      - `"code_execution_20260521"`

    - `allowed_domains: optional array of string or null`

      List of domains to allow fetching from

    - `blocked_domains: optional array of string or null`

      List of domains to block fetching from

    - `cache_control: optional BetaCacheControlEphemeral or null`

      Create a cache control breakpoint at this content block.

    - `citations: optional BetaCitationsConfigParam or null`

      Citations configuration for fetched documents. Citations are disabled by default.

      - `enabled: optional boolean`

    - `defer_loading: optional boolean`

      If true, tool will not be included in initial system prompt. Only loaded when returned via tool_reference from tool search.

    - `max_content_tokens: optional number or null`

      Maximum number of tokens used by including web page text content in the context. The limit is approximate and does not apply to binary content such as PDFs.

      minimum: 1

    - `max_uses: optional number or null`

      Maximum number of times the tool can be used in the API request.

      minimum: 1

    - `strict: optional boolean`

      When true, guarantees schema validation on tool names and inputs

    - `url_sources: optional BetaWebFetchURLSources or null`

      Which sources contribute to the set of URLs the tool may fetch. Omitted means every source.

      - `client_tool_results: optional BetaWebFetchURLSourceAll or BetaWebFetchURLSourceNone or BetaWebFetchURLSourceOnly or BetaWebFetchURLSourceExcept`

        Which client tools' results contribute fetchable URLs: "all", "none", or an only or except list of client tool names from tools[].

        - `BetaWebFetchURLSourceAll object`

          The `url_sources` variant under which a source contributes in
          full: every result of the tool filter's source, or all user input.

          - `type: "all"`

        - `BetaWebFetchURLSourceNone object`

          The `url_sources` variant under which a source contributes nothing:
          no result of the tool filter's source, or no user input.

          - `type: "none"`

        - `BetaWebFetchURLSourceOnly object`

          The tool filter variant under which only the named tools' results
          contribute.

          - `type: "only"`

          - `tools: array of BetaWebFetchURLSourceToolReference`

            - `type: "tool_reference"`

            - `name: string`

        - `BetaWebFetchURLSourceExcept object`

          The tool filter variant under which every result but the named
          tools' contributes.

          - `type: "except"`

          - `tools: array of BetaWebFetchURLSourceToolReference`

            - `type: "tool_reference"`

            - `name: string`

      - `server_tool_results: optional BetaWebFetchURLSourceAll or BetaWebFetchURLSourceNone or BetaWebFetchURLSourceOnly or BetaWebFetchURLSourceExcept`

        Which server tools' results contribute fetchable URLs: "all", "none", or an only or except list of server tool names from tools[]; only web_search and web_fetch results ever contribute.

        - `BetaWebFetchURLSourceAll object`

          The `url_sources` variant under which a source contributes in
          full: every result of the tool filter's source, or all user input.

        - `BetaWebFetchURLSourceNone object`

          The `url_sources` variant under which a source contributes nothing:
          no result of the tool filter's source, or no user input.

        - `BetaWebFetchURLSourceOnly object`

          The tool filter variant under which only the named tools' results
          contribute.

        - `BetaWebFetchURLSourceExcept object`

          The tool filter variant under which every result but the named
          tools' contributes.

      - `user_input: optional BetaWebFetchURLSourceAll or BetaWebFetchURLSourceNone`

        Whether URLs in user messages are fetchable: "all" or "none".

        - `BetaWebFetchURLSourceAll object`

          The `url_sources` variant under which a source contributes in
          full: every result of the tool filter's source, or all user input.

        - `BetaWebFetchURLSourceNone object`

          The `url_sources` variant under which a source contributes nothing:
          no result of the tool filter's source, or no user input.

  - `BetaWebSearchTool20260209 object`

    - `type: "web_search_20260209"`

    - `name: "web_search"`

      Name of the tool.

      This is how the tool will be called by the model and in `tool_use` blocks.

    - `allowed_callers: optional array of "direct" or "code_execution_20250825" or "code_execution_20260120" or "code_execution_20260521"`

      - `"direct"`

      - `"code_execution_20250825"`

      - `"code_execution_20260120"`

      - `"code_execution_20260521"`

    - `allowed_domains: optional array of string or null`

      If provided, only these domains will be included in results. Cannot be used alongside `blocked_domains`.

    - `blocked_domains: optional array of string or null`

      If provided, these domains will never appear in results. Cannot be used alongside `allowed_domains`.

    - `cache_control: optional BetaCacheControlEphemeral or null`

      Create a cache control breakpoint at this content block.

    - `defer_loading: optional boolean`

      If true, tool will not be included in initial system prompt. Only loaded when returned via tool_reference from tool search.

    - `max_uses: optional number or null`

      Maximum number of times the tool can be used in the API request.

      minimum: 1

    - `strict: optional boolean`

      When true, guarantees schema validation on tool names and inputs

    - `user_location: optional BetaUserLocation or null`

      Parameters for the user's location. Used to provide more relevant search results.

  - `BetaWebFetchTool20260209 object`

    - `type: "web_fetch_20260209"`

    - `name: "web_fetch"`

      Name of the tool.

      This is how the tool will be called by the model and in `tool_use` blocks.

    - `allowed_callers: optional array of "direct" or "code_execution_20250825" or "code_execution_20260120" or "code_execution_20260521"`

      - `"direct"`

      - `"code_execution_20250825"`

      - `"code_execution_20260120"`

      - `"code_execution_20260521"`

    - `allowed_domains: optional array of string or null`

      List of domains to allow fetching from

    - `blocked_domains: optional array of string or null`

      List of domains to block fetching from

    - `cache_control: optional BetaCacheControlEphemeral or null`

      Create a cache control breakpoint at this content block.

    - `citations: optional BetaCitationsConfigParam or null`

      Citations configuration for fetched documents. Citations are disabled by default.

    - `defer_loading: optional boolean`

      If true, tool will not be included in initial system prompt. Only loaded when returned via tool_reference from tool search.

    - `max_content_tokens: optional number or null`

      Maximum number of tokens used by including web page text content in the context. The limit is approximate and does not apply to binary content such as PDFs.

      minimum: 1

    - `max_uses: optional number or null`

      Maximum number of times the tool can be used in the API request.

      minimum: 1

    - `strict: optional boolean`

      When true, guarantees schema validation on tool names and inputs

    - `url_sources: optional BetaWebFetchURLSources or null`

      Which sources contribute to the set of URLs the tool may fetch. Omitted means every source.

  - `BetaWebFetchTool20260309 object`

    Web fetch tool with use_cache parameter for bypassing cached content.

    - `type: "web_fetch_20260309"`

    - `name: "web_fetch"`

      Name of the tool.

      This is how the tool will be called by the model and in `tool_use` blocks.

    - `allowed_callers: optional array of "direct" or "code_execution_20250825" or "code_execution_20260120" or "code_execution_20260521"`

      - `"direct"`

      - `"code_execution_20250825"`

      - `"code_execution_20260120"`

      - `"code_execution_20260521"`

    - `allowed_domains: optional array of string or null`

      List of domains to allow fetching from

    - `blocked_domains: optional array of string or null`

      List of domains to block fetching from

    - `cache_control: optional BetaCacheControlEphemeral or null`

      Create a cache control breakpoint at this content block.

    - `citations: optional BetaCitationsConfigParam or null`

      Citations configuration for fetched documents. Citations are disabled by default.

    - `defer_loading: optional boolean`

      If true, tool will not be included in initial system prompt. Only loaded when returned via tool_reference from tool search.

    - `max_content_tokens: optional number or null`

      Maximum number of tokens used by including web page text content in the context. The limit is approximate and does not apply to binary content such as PDFs.

      minimum: 1

    - `max_uses: optional number or null`

      Maximum number of times the tool can be used in the API request.

      minimum: 1

    - `strict: optional boolean`

      When true, guarantees schema validation on tool names and inputs

    - `url_sources: optional BetaWebFetchURLSources or null`

      Which sources contribute to the set of URLs the tool may fetch. Omitted means every source.

    - `use_cache: optional boolean`

      Whether to use cached content. Set to false to bypass the cache and fetch fresh content. Only set to false when the user explicitly requests fresh content or when fetching rapidly-changing sources.

  - `BetaWebSearchTool20260318 object`

    - `type: "web_search_20260318"`

    - `name: "web_search"`

      Name of the tool.

      This is how the tool will be called by the model and in `tool_use` blocks.

    - `allowed_callers: optional array of "direct" or "code_execution_20250825" or "code_execution_20260120" or "code_execution_20260521"`

      - `"direct"`

      - `"code_execution_20250825"`

      - `"code_execution_20260120"`

      - `"code_execution_20260521"`

    - `allowed_domains: optional array of string or null`

      If provided, only these domains will be included in results. Cannot be used alongside `blocked_domains`.

    - `blocked_domains: optional array of string or null`

      If provided, these domains will never appear in results. Cannot be used alongside `allowed_domains`.

    - `cache_control: optional BetaCacheControlEphemeral or null`

      Create a cache control breakpoint at this content block.

    - `defer_loading: optional boolean`

      If true, tool will not be included in initial system prompt. Only loaded when returned via tool_reference from tool search.

    - `max_uses: optional number or null`

      Maximum number of times the tool can be used in the API request.

      minimum: 1

    - `response_inclusion: optional "full" or "excluded"`

      How this tool's result blocks appear in the API response when the result was consumed by a completed code_execution call in the same turn. 'full' returns the complete content (default). 'excluded' drops the nested server_tool_use and result block pair entirely. Results from direct calls, or from code_execution calls that paused before completing, are always returned in full so they can be sent back on the next turn.

      - `"full"`

      - `"excluded"`

    - `strict: optional boolean`

      When true, guarantees schema validation on tool names and inputs

    - `user_location: optional BetaUserLocation or null`

      Parameters for the user's location. Used to provide more relevant search results.

  - `BetaWebFetchTool20260318 object`

    - `type: "web_fetch_20260318"`

    - `name: "web_fetch"`

      Name of the tool.

      This is how the tool will be called by the model and in `tool_use` blocks.

    - `allowed_callers: optional array of "direct" or "code_execution_20250825" or "code_execution_20260120" or "code_execution_20260521"`

      - `"direct"`

      - `"code_execution_20250825"`

      - `"code_execution_20260120"`

      - `"code_execution_20260521"`

    - `allowed_domains: optional array of string or null`

      List of domains to allow fetching from

    - `blocked_domains: optional array of string or null`

      List of domains to block fetching from

    - `cache_control: optional BetaCacheControlEphemeral or null`

      Create a cache control breakpoint at this content block.

    - `citations: optional BetaCitationsConfigParam or null`

      Citations configuration for fetched documents. Citations are disabled by default.

    - `defer_loading: optional boolean`

      If true, tool will not be included in initial system prompt. Only loaded when returned via tool_reference from tool search.

    - `max_content_tokens: optional number or null`

      Maximum number of tokens used by including web page text content in the context. The limit is approximate and does not apply to binary content such as PDFs.

      minimum: 1

    - `max_uses: optional number or null`

      Maximum number of times the tool can be used in the API request.

      minimum: 1

    - `response_inclusion: optional "full" or "excluded"`

      How this tool's result blocks appear in the API response when the result was consumed by a completed code_execution call in the same turn. 'full' returns the complete content (default). 'excluded' drops the nested server_tool_use and result block pair entirely. Results from direct calls, or from code_execution calls that paused before completing, are always returned in full so they can be sent back on the next turn.

      - `"full"`

      - `"excluded"`

    - `strict: optional boolean`

      When true, guarantees schema validation on tool names and inputs

    - `url_sources: optional BetaWebFetchURLSources or null`

      Which sources contribute to the set of URLs the tool may fetch. Omitted means every source.

    - `use_cache: optional boolean`

      Whether to use cached content. Set to false to bypass the cache and fetch fresh content. Only set to false when the user explicitly requests fresh content or when fetching rapidly-changing sources.

  - `BetaAdvisorTool20260301 object`

    - `type: "advisor_20260301"`

    - `model: Model`

      The model that will complete your prompt.

      See [models](https://docs.anthropic.com/en/docs/models-overview) for additional details and options.

      - `"claude-opus-5-6"`

        Powerful intelligence for coding, knowledge work, and long-running agents

      - `"claude-sonnet-5-6"`

        Efficient model for coding and agents

      - `"claude-fable-5-2"`

        Built for the most ambitious work in coding, enterprise workflows, and the sciences

      - `"claude-mythos-5-2"`

        Built for the most demanding cybersecurity and life sciences research, available through verification programs

      - `"claude-haiku-5-5"`

        Fastest model for high-volume, real-time tasks

      - `"claude-sonnet-5-5"`

        Efficient model for coding and agents

      - `"claude-fable-5-1"`

        Frontier intelligence for ambitious tasks across coding, scientific discovery, and enterprise workflows

      - `"claude-opus-5-5"`

        Powerful intelligence for coding, knowledge work, and long-running agents

      - `"claude-mythos-5-1"`

        Our most capable model for cybersecurity and biology research, available through trusted access programs

      - `"claude-sonnet-5"`

        Efficient model for coding and agents

      - `"claude-fable-5"`

        Next generation of intelligence for the hardest knowledge work and coding problems

      - `"claude-mythos-5"`

        Most capable model for cybersecurity and biology research

      - `"claude-opus-5"`

        Powerful intelligence for long-running agents and coding

      - `"claude-opus-4-8"`

        Powerful intelligence for long-running agents and coding

      - `"claude-opus-4-7"`

        Powerful intelligence for long-running agents and coding

      - `"claude-opus-4-6"`

        Powerful intelligence for long-running agents and coding

      - `"claude-sonnet-4-6"`

        Best combination of speed and intelligence

      - `"claude-haiku-4-5"`

      - `"claude-haiku-4-5-20251001"`

      - `"claude-opus-4-5"`

        **Deprecated**: Will reach end-of-life on January 22, 2027. Please migrate to claude-opus-5-5. Visit https://docs.anthropic.com/en/docs/resources/model-deprecations for more information.

        Powerful intelligence for long-running agents and coding

      - `"claude-opus-4-5-20251101"`

        **Deprecated**: Will reach end-of-life on January 22, 2027. Please migrate to claude-opus-5-5. Visit https://docs.anthropic.com/en/docs/resources/model-deprecations for more information.

        Powerful intelligence for long-running agents and coding

      - `string`

    - `name: "advisor"`

      Name of the tool.

      This is how the tool will be called by the model and in `tool_use` blocks.

    - `allowed_callers: optional array of "direct" or "code_execution_20250825" or "code_execution_20260120" or "code_execution_20260521"`

      - `"direct"`

      - `"code_execution_20250825"`

      - `"code_execution_20260120"`

      - `"code_execution_20260521"`

    - `cache_control: optional BetaCacheControlEphemeral or null`

      Create a cache control breakpoint at this content block.

    - `caching: optional BetaCacheControlEphemeral or null`

      Caching for the advisor's own prompt. When set, each advisor call writes a cache entry at the given TTL so subsequent calls in the same conversation read the stable prefix. When omitted, the advisor prompt is not cached.

    - `defer_loading: optional boolean`

      If true, tool will not be included in initial system prompt. Only loaded when returned via tool_reference from tool search.

    - `max_tokens: optional number or null`

      Bounds the advisor's total output (thinking + text) per call. When the advisor hits this cap, the returned advisor_result or advisor_redacted_result block carries stop_reason='max_tokens', and a truncation note is appended to the advice text the worker model sees (inside the encrypted blob in redacted mode). When set, the API also passes the advisor its remaining-token budget, so the advisor shapes its output toward the cap. When omitted, the advisor model's default output cap applies and the API doesn't pass a budget.

      minimum: 1024

    - `max_uses: optional number or null`

      Maximum number of times the tool can be used in the API request.

      minimum: 1

    - `strict: optional boolean`

      When true, guarantees schema validation on tool names and inputs

  - `BetaToolSearchToolBM25_20251119 object`

    - `type: "tool_search_tool_bm25_20251119" or "tool_search_tool_bm25"`

      - `"tool_search_tool_bm25_20251119"`

      - `"tool_search_tool_bm25"`

    - `name: "tool_search_tool_bm25"`

      Name of the tool.

      This is how the tool will be called by the model and in `tool_use` blocks.

    - `allowed_callers: optional array of "direct" or "code_execution_20250825" or "code_execution_20260120" or "code_execution_20260521"`

      - `"direct"`

      - `"code_execution_20250825"`

      - `"code_execution_20260120"`

      - `"code_execution_20260521"`

    - `cache_control: optional BetaCacheControlEphemeral or null`

      Create a cache control breakpoint at this content block.

    - `defer_loading: optional boolean`

      If true, tool will not be included in initial system prompt. Only loaded when returned via tool_reference from tool search.

    - `strict: optional boolean`

      When true, guarantees schema validation on tool names and inputs

  - `BetaToolSearchToolRegex20251119 object`

    - `type: "tool_search_tool_regex_20251119" or "tool_search_tool_regex"`

      - `"tool_search_tool_regex_20251119"`

      - `"tool_search_tool_regex"`

    - `name: "tool_search_tool_regex"`

      Name of the tool.

      This is how the tool will be called by the model and in `tool_use` blocks.

    - `allowed_callers: optional array of "direct" or "code_execution_20250825" or "code_execution_20260120" or "code_execution_20260521"`

      - `"direct"`

      - `"code_execution_20250825"`

      - `"code_execution_20260120"`

      - `"code_execution_20260521"`

    - `cache_control: optional BetaCacheControlEphemeral or null`

      Create a cache control breakpoint at this content block.

    - `defer_loading: optional boolean`

      If true, tool will not be included in initial system prompt. Only loaded when returned via tool_reference from tool search.

    - `strict: optional boolean`

      When true, guarantees schema validation on tool names and inputs

  - `BetaMCPToolset object`

    Configuration for a group of tools from an MCP server.

    Allows configuring enabled status and defer_loading for all tools
    from an MCP server, with optional per-tool overrides.

    - `type: "mcp_toolset"`

    - `mcp_server_name: string`

      Name of the MCP server to configure tools for

      minLength: 1, maxLength: 255

    - `cache_control: optional BetaCacheControlEphemeral or null`

      Create a cache control breakpoint at this content block.

    - `configs: optional map[BetaMCPToolConfig] or null`

      Configuration overrides for specific tools, keyed by tool name

      - `defer_loading: optional boolean`

      - `enabled: optional boolean`

    - `default_config: optional BetaMCPToolDefaultConfig`

      Default configuration applied to all tools from this server

      - `defer_loading: optional boolean`

      - `enabled: optional boolean`

    - `tools: optional array of BetaMCPToolParam or null`

      The server's tool listing, pinned: when present, the server is not asked for its tools before sampling and exactly these entries, with `default_config` and `configs` applied, are the toolset's tools. Copy it from the `mcp_tool_listing` block of an earlier response.

      - `input_schema: map[unknown]`

        The tool's input schema as the MCP server lists it, verbatim.

      - `name: string`

        The tool's name as the MCP server lists it (not prefixed with the server name).

        minLength: 1

      - `description: optional string or null`

        The tool's description as the MCP server lists it.

  - `BetaWaitTool20261101 object`

    The tool that the model calls when it has nothing to do until a running
    tool call has a result.

    Declare it from the first request of a conversation, so that `tools` does not
    change midway. A request must declare it once `messages` holds a `tool_result`
    whose `status` is `running`, or a later result for the same call.

    The API does not wait. After a `wait` call, send your next request when a
    result is ready, or when any `timeout_seconds` in the `wait` call's input or
    your `max_wait_seconds` has passed. In that request, answer the `wait` call
    with a `tool_result` of its own, and send each ready result as a `tool_result`
    with the `tool_use_id` of the call that it belongs to.

    - `type: "wait_20261101"`

    - `name: "wait"`

      Name of the tool.

      This is how the tool will be called by the model and in `tool_use` blocks.

    - `cache_control: optional BetaCacheControlEphemeral or null`

      Create a cache control breakpoint at this content block.

    - `max_wait_seconds: optional number`

      The longest that one wait may last, in seconds. The model is told this limit. The API does not enforce it, so your code must end the wait.

      minimum: 1, maximum: 86400

### Beta Tool Use Block

- `BetaToolUseBlock object`

  - `type: "tool_use"`

    default: tool_use

  - `id: string`

    pattern: ^[a-zA-Z0-9_-]+$

  - `input: map[unknown]`

  - `name: string`

    minLength: 1

  - `caller: optional BetaDirectCaller or BetaServerToolCaller or BetaServerToolCaller20260120`

    - `BetaDirectCaller object`

      Tool invocation directly from the model.

      - `type: "direct"`

    - `BetaServerToolCaller object`

      Tool invocation generated by a server-side tool.

      - `type: "code_execution_20250825"`

      - `tool_id: string`

        pattern: ^srvtoolu_[a-zA-Z0-9_]+$

    - `BetaServerToolCaller20260120 object`

      - `type: "code_execution_20260120"`

      - `tool_id: string`

        pattern: ^srvtoolu_[a-zA-Z0-9_]+$

  - `toolset_name: optional string or null`

    For a toolset member tool_use, the toolset family.

    minLength: 1, maxLength: 64, pattern: ^[a-zA-Z0-9_-]+$

### Beta Tool Use Block Param

- `BetaToolUseBlockParam object`

  - `type: "tool_use"`

  - `id: string`

    pattern: ^[a-zA-Z0-9_-]+$

  - `input: map[unknown]`

  - `name: string`

    minLength: 1, maxLength: 200

  - `cache_control: optional BetaCacheControlEphemeral or null`

    Create a cache control breakpoint at this content block.

    - `type: "ephemeral"`

    - `ttl: optional "5m" or "1h"`

      The time-to-live for the cache control breakpoint.

      This may be one the following values:

      - `5m`: 5 minutes
      - `1h`: 1 hour

      Defaults to `5m`. See [prompt caching pricing](https://platform.claude.com/docs/en/build-with-claude/prompt-caching?sdk=http) for details.

      - `"5m"`

      - `"1h"`

  - `caller: optional BetaDirectCaller or BetaServerToolCaller or BetaServerToolCaller20260120`

    - `BetaDirectCaller object`

      Tool invocation directly from the model.

      - `type: "direct"`

    - `BetaServerToolCaller object`

      Tool invocation generated by a server-side tool.

      - `type: "code_execution_20250825"`

      - `tool_id: string`

        pattern: ^srvtoolu_[a-zA-Z0-9_]+$

    - `BetaServerToolCaller20260120 object`

      - `type: "code_execution_20260120"`

      - `tool_id: string`

        pattern: ^srvtoolu_[a-zA-Z0-9_]+$

  - `toolset_name: optional string or null`

    For a toolset member tool_use, the toolset family this member belongs to.

    minLength: 1, maxLength: 64, pattern: ^[a-zA-Z0-9_-]+$

### Beta Tool Use Caller

- `BetaToolUseCaller = BetaDirectCaller or BetaServerToolCaller or BetaServerToolCaller20260120`

  Which party invoked the tool call: the model directly, or a server tool on its behalf.

  - `BetaDirectCaller object`

    Tool invocation directly from the model.

    - `type: "direct"`

  - `BetaServerToolCaller object`

    Tool invocation generated by a server-side tool.

    - `type: "code_execution_20250825"`

    - `tool_id: string`

      pattern: ^srvtoolu_[a-zA-Z0-9_]+$

  - `BetaServerToolCaller20260120 object`

    - `type: "code_execution_20260120"`

    - `tool_id: string`

      pattern: ^srvtoolu_[a-zA-Z0-9_]+$

### Beta Tool Use Stop Details

- `BetaToolUseStopDetails object`

  The model called one or more tools.

  - `type: "tool_use"`

    default: tool_use

### Beta Tool Uses Keep

- `BetaToolUsesKeep object`

  - `type: "tool_uses"`

  - `value: number`

    minimum: 0

### Beta Tool Uses Trigger

- `BetaToolUsesTrigger object`

  - `type: "tool_uses"`

  - `value: number`

    minimum: 1

### Beta Toolset Tool Use Block

- `BetaToolsetToolUseBlock = BetaBrowserToolUseBlock or BetaComputerToolUseBlock or BetaToolUseBlock`

  - `BetaBrowserToolUseBlock = BetaBrowserNavigateToolUseBlock or BetaBrowserListTabsToolUseBlock or BetaBrowserNewTabToolUseBlock or 28 more`

    - `BetaBrowserNavigateToolUseBlock object`

      - `type: "tool_use"`

        default: tool_use

      - `id: string`

        pattern: ^[a-zA-Z0-9_-]+$

      - `input: BetaBrowserNavigateInput`

        Navigate to a URL, or go back/forward/reload in history. The protocol may be
        omitted (defaults to https://).

        - `url: string`

          The URL to navigate to, or "back" / "forward" / "reload" for history navigation.

        - `tab_id: optional string or null`

          Tab to act on. Defaults to the active tab when omitted.

      - `name: "navigate"`

      - `toolset_name: "browser"`

      - `caller: optional BetaToolUseCaller`

        Which party invoked the tool call: the model directly, or a server tool on its behalf.

        - `BetaDirectCaller object`

          Tool invocation directly from the model.

          - `type: "direct"`

        - `BetaServerToolCaller object`

          Tool invocation generated by a server-side tool.

          - `type: "code_execution_20250825"`

          - `tool_id: string`

            pattern: ^srvtoolu_[a-zA-Z0-9_]+$

        - `BetaServerToolCaller20260120 object`

          - `type: "code_execution_20260120"`

          - `tool_id: string`

            pattern: ^srvtoolu_[a-zA-Z0-9_]+$

    - `BetaBrowserListTabsToolUseBlock object`

      - `type: "tool_use"`

        default: tool_use

      - `id: string`

        pattern: ^[a-zA-Z0-9_-]+$

      - `input: BetaBrowserListTabsInput`

        List all open tabs with each tab's tab_id, title, and URL.

      - `name: "list_tabs"`

      - `toolset_name: "browser"`

      - `caller: optional BetaToolUseCaller`

        Which party invoked the tool call: the model directly, or a server tool on its behalf.

    - `BetaBrowserNewTabToolUseBlock object`

      - `type: "tool_use"`

        default: tool_use

      - `id: string`

        pattern: ^[a-zA-Z0-9_-]+$

      - `input: BetaBrowserNewTabInput`

        Open a new empty tab and return its tab_id.

      - `name: "new_tab"`

      - `toolset_name: "browser"`

      - `caller: optional BetaToolUseCaller`

        Which party invoked the tool call: the model directly, or a server tool on its behalf.

    - `BetaBrowserSwitchTabToolUseBlock object`

      - `type: "tool_use"`

        default: tool_use

      - `id: string`

        pattern: ^[a-zA-Z0-9_-]+$

      - `input: BetaBrowserSwitchTabInput`

        Make the tab with the given tab_id the active tab — the tab that actions without
        a tab_id apply to.

        - `tab_id: string`

          The tab to switch to.

      - `name: "switch_tab"`

      - `toolset_name: "browser"`

      - `caller: optional BetaToolUseCaller`

        Which party invoked the tool call: the model directly, or a server tool on its behalf.

    - `BetaBrowserCloseTabToolUseBlock object`

      - `type: "tool_use"`

        default: tool_use

      - `id: string`

        pattern: ^[a-zA-Z0-9_-]+$

      - `input: BetaBrowserCloseTabInput`

        Close the tab with the given tab_id.

        - `tab_id: string`

          The tab to close.

      - `name: "close_tab"`

      - `toolset_name: "browser"`

      - `caller: optional BetaToolUseCaller`

        Which party invoked the tool call: the model directly, or a server tool on its behalf.

    - `BetaBrowserReadPageToolUseBlock object`

      - `type: "tool_use"`

        default: tool_use

      - `id: string`

        pattern: ^[a-zA-Z0-9_-]+$

      - `input: BetaBrowserReadPageInput`

        Return a structured accessibility tree of the page (or the subtree rooted at
        `ref`), with element references like [ref_7] that can be used as targets on later
        actions. Output is capped at 50,000 characters — narrow with `ref` or a smaller
        `depth` when exceeded.

        - `depth: optional number or null`

          Maximum tree depth. Default 15.

          minimum: 1

        - `filter: optional BetaBrowserReadPageFilter or null`

          Which elements to include. Omitted: every visible element. "interactive": interactive elements only. "all": additionally includes off-viewport elements.

          - `"all"`

          - `"interactive"`

        - `ref: optional string or null`

          Element reference to read a subtree from. Omit to read from the page root.

        - `tab_id: optional string or null`

          Tab to act on. Defaults to the active tab when omitted.

      - `name: "read_page"`

      - `toolset_name: "browser"`

      - `caller: optional BetaToolUseCaller`

        Which party invoked the tool call: the model directly, or a server tool on its behalf.

    - `BetaBrowserGetPageTextToolUseBlock object`

      - `type: "tool_use"`

        default: tool_use

      - `id: string`

        pattern: ^[a-zA-Z0-9_-]+$

      - `input: BetaBrowserGetPageTextInput`

        Return the page's visible text content as plain text, prioritizing article
        content. Suited to articles, documentation, and other text-heavy pages.

        - `tab_id: optional string or null`

          Tab to act on. Defaults to the active tab when omitted.

      - `name: "get_page_text"`

      - `toolset_name: "browser"`

      - `caller: optional BetaToolUseCaller`

        Which party invoked the tool call: the model directly, or a server tool on its behalf.

    - `BetaBrowserReadConsoleToolUseBlock object`

      - `type: "tool_use"`

        default: tool_use

      - `id: string`

        pattern: ^[a-zA-Z0-9_-]+$

      - `input: BetaBrowserReadConsoleInput`

        Return console output (log entries, errors, warnings) accumulated since the
        driver attached to the tab and since the last read, one line per entry. An empty
        result does not mean no traffic for a tab that predates attach.

        - `tab_id: optional string or null`

          Tab to act on. Defaults to the active tab when omitted.

      - `name: "read_console"`

      - `toolset_name: "browser"`

      - `caller: optional BetaToolUseCaller`

        Which party invoked the tool call: the model directly, or a server tool on its behalf.

    - `BetaBrowserReadNetworkToolUseBlock object`

      - `type: "tool_use"`

        default: tool_use

      - `id: string`

        pattern: ^[a-zA-Z0-9_-]+$

      - `input: BetaBrowserReadNetworkInput`

        Return the network requests (method, URL, status, MIME type, timing) recorded
        since the driver attached to the tab and since the last read, one line per entry.
        An empty result does not mean no traffic for a tab that predates attach.

        - `tab_id: optional string or null`

          Tab to act on. Defaults to the active tab when omitted.

      - `name: "read_network"`

      - `toolset_name: "browser"`

      - `caller: optional BetaToolUseCaller`

        Which party invoked the tool call: the model directly, or a server tool on its behalf.

    - `BetaBrowserFindToolUseBlock object`

      - `type: "tool_use"`

        default: tool_use

      - `id: string`

        pattern: ^[a-zA-Z0-9_-]+$

      - `input: BetaBrowserFindInput`

        Find elements matching a natural-language description (e.g. "search bar", "add to
        cart button") and return up to 20 matches with element references.

        - `query: string`

          Natural-language description of the element(s) to find.

        - `tab_id: optional string or null`

          Tab to act on. Defaults to the active tab when omitted.

      - `name: "find"`

      - `toolset_name: "browser"`

      - `caller: optional BetaToolUseCaller`

        Which party invoked the tool call: the model directly, or a server tool on its behalf.

    - `BetaBrowserFormInputToolUseBlock object`

      - `type: "tool_use"`

        default: tool_use

      - `id: string`

        pattern: ^[a-zA-Z0-9_-]+$

      - `input: BetaBrowserFormInputInput`

        Set the value of a form element (input, textarea, select, checkbox). Use a
        boolean for checkboxes, an option value or text for selects.

        - `target: BetaBrowserRefTarget`

          An element on the page, identified by a reference from a prior `read_page` or
          `find` result. References are scoped to the tab that produced them and become
          stale after navigation or a major re-render.

          - `type: "ref"`

          - `ref: string`

            An element reference (e.g. "ref_7") returned by a prior `read_page` or `find` result.

        - `value: BetaBrowserFormInputValue`

          The value to set.

          - `string`

          - `number`

          - `boolean`

        - `tab_id: optional string or null`

          Tab to act on. Defaults to the active tab when omitted.

      - `name: "form_input"`

      - `toolset_name: "browser"`

      - `caller: optional BetaToolUseCaller`

        Which party invoked the tool call: the model directly, or a server tool on its behalf.

    - `BetaBrowserFileUploadToolUseBlock object`

      - `type: "tool_use"`

        default: tool_use

      - `id: string`

        pattern: ^[a-zA-Z0-9_-]+$

      - `input: BetaBrowserFileUploadInput`

        Set the value of a file-input element to one or more files. The target must be an
        element reference; at least one of paths or document_ids is required.

        - `target: BetaBrowserRefTarget`

          An element on the page, identified by a reference from a prior `read_page` or
          `find` result. References are scoped to the tab that produced them and become
          stale after navigation or a major re-render.

        - `document_ids: optional array of string or null`

          References to files the harness has staged, for deployments where the browser executor cannot read the caller's filesystem.

          minItems: 1

        - `paths: optional array of string or null`

          File paths on the browser executor's filesystem.

          minItems: 1

        - `tab_id: optional string or null`

          Tab to act on. Defaults to the active tab when omitted.

      - `name: "file_upload"`

      - `toolset_name: "browser"`

      - `caller: optional BetaToolUseCaller`

        Which party invoked the tool call: the model directly, or a server tool on its behalf.

    - `BetaBrowserScrollToToolUseBlock object`

      - `type: "tool_use"`

        default: tool_use

      - `id: string`

        pattern: ^[a-zA-Z0-9_-]+$

      - `input: BetaBrowserScrollToInput`

        Scroll an element into view.

        - `target: BetaBrowserRefTarget`

          An element on the page, identified by a reference from a prior `read_page` or
          `find` result. References are scoped to the tab that produced them and become
          stale after navigation or a major re-render.

        - `tab_id: optional string or null`

          Tab to act on. Defaults to the active tab when omitted.

      - `name: "scroll_to"`

      - `toolset_name: "browser"`

      - `caller: optional BetaToolUseCaller`

        Which party invoked the tool call: the model directly, or a server tool on its behalf.

    - `BetaBrowserScreenshotToolUseBlock object`

      - `type: "tool_use"`

        default: tool_use

      - `id: string`

        pattern: ^[a-zA-Z0-9_-]+$

      - `input: BetaBrowserScreenshotInput`

        Capture the current browser viewport.

        - `tab_id: optional string or null`

          Tab to act on. Defaults to the active tab when omitted.

      - `name: "screenshot"`

      - `toolset_name: "browser"`

      - `caller: optional BetaToolUseCaller`

        Which party invoked the tool call: the model directly, or a server tool on its behalf.

    - `BetaBrowserZoomToolUseBlock object`

      - `type: "tool_use"`

        default: tool_use

      - `id: string`

        pattern: ^[a-zA-Z0-9_-]+$

      - `input: BetaBrowserZoomInput`

        Return a cropped screenshot of the given viewport region, scaled up for closer
        inspection — useful for small icons, buttons, or text. Coordinates are in the
        same viewport-pixel space as a full screenshot.

        - `region: array of number`

          [x0, y0, x1, y1] in viewport pixels.

          minItems: 4, maxItems: 4

        - `tab_id: optional string or null`

          Tab to act on. Defaults to the active tab when omitted.

      - `name: "zoom"`

      - `toolset_name: "browser"`

      - `caller: optional BetaToolUseCaller`

        Which party invoked the tool call: the model directly, or a server tool on its behalf.

    - `BetaBrowserLeftClickToolUseBlock object`

      - `type: "tool_use"`

        default: tool_use

      - `id: string`

        pattern: ^[a-zA-Z0-9_-]+$

      - `input: BetaBrowserLeftClickInput`

        Left-click at a viewport coordinate or on an element by reference.

        - `target: BetaBrowserClickTarget`

          Where to act: either a viewport coordinate or an element reference.

          - `BetaBrowserCoordinateTarget object`

            A point in the browser viewport, in viewport pixels (the same frame as a
            full-viewport screenshot).

            - `type: "coordinate"`

            - `x: number`

              Pixels from the left edge of the viewport.

              minimum: 0

            - `y: number`

              Pixels from the top edge of the viewport.

              minimum: 0

          - `BetaBrowserRefTarget object`

            An element on the page, identified by a reference from a prior `read_page` or
            `find` result. References are scoped to the tab that produced them and become
            stale after navigation or a major re-render.

        - `modifiers: optional string or null`

          Optional modifier key chord to hold for the duration of this action (e.g. "shift", "ctrl+shift", "cmd+alt").

        - `tab_id: optional string or null`

          Tab to act on. Defaults to the active tab when omitted.

      - `name: "left_click"`

      - `toolset_name: "browser"`

      - `caller: optional BetaToolUseCaller`

        Which party invoked the tool call: the model directly, or a server tool on its behalf.

    - `BetaBrowserRightClickToolUseBlock object`

      - `type: "tool_use"`

        default: tool_use

      - `id: string`

        pattern: ^[a-zA-Z0-9_-]+$

      - `input: BetaBrowserRightClickInput`

        Right-click at a viewport coordinate or on an element by reference.

        - `target: BetaBrowserClickTarget`

          Where to act: either a viewport coordinate or an element reference.

        - `modifiers: optional string or null`

          Optional modifier key chord to hold for the duration of this action (e.g. "shift", "ctrl+shift", "cmd+alt").

        - `tab_id: optional string or null`

          Tab to act on. Defaults to the active tab when omitted.

      - `name: "right_click"`

      - `toolset_name: "browser"`

      - `caller: optional BetaToolUseCaller`

        Which party invoked the tool call: the model directly, or a server tool on its behalf.

    - `BetaBrowserMiddleClickToolUseBlock object`

      - `type: "tool_use"`

        default: tool_use

      - `id: string`

        pattern: ^[a-zA-Z0-9_-]+$

      - `input: BetaBrowserMiddleClickInput`

        Middle-click at a viewport coordinate or on an element by reference.

        - `target: BetaBrowserClickTarget`

          Where to act: either a viewport coordinate or an element reference.

        - `modifiers: optional string or null`

          Optional modifier key chord to hold for the duration of this action (e.g. "shift", "ctrl+shift", "cmd+alt").

        - `tab_id: optional string or null`

          Tab to act on. Defaults to the active tab when omitted.

      - `name: "middle_click"`

      - `toolset_name: "browser"`

      - `caller: optional BetaToolUseCaller`

        Which party invoked the tool call: the model directly, or a server tool on its behalf.

    - `BetaBrowserDoubleClickToolUseBlock object`

      - `type: "tool_use"`

        default: tool_use

      - `id: string`

        pattern: ^[a-zA-Z0-9_-]+$

      - `input: BetaBrowserDoubleClickInput`

        Double left-click at a viewport coordinate or on an element by reference.

        - `target: BetaBrowserClickTarget`

          Where to act: either a viewport coordinate or an element reference.

        - `modifiers: optional string or null`

          Optional modifier key chord to hold for the duration of this action (e.g. "shift", "ctrl+shift", "cmd+alt").

        - `tab_id: optional string or null`

          Tab to act on. Defaults to the active tab when omitted.

      - `name: "double_click"`

      - `toolset_name: "browser"`

      - `caller: optional BetaToolUseCaller`

        Which party invoked the tool call: the model directly, or a server tool on its behalf.

    - `BetaBrowserTripleClickToolUseBlock object`

      - `type: "tool_use"`

        default: tool_use

      - `id: string`

        pattern: ^[a-zA-Z0-9_-]+$

      - `input: BetaBrowserTripleClickInput`

        Triple left-click at a viewport coordinate or on an element by reference
        (typically selects a line or paragraph).

        - `target: BetaBrowserClickTarget`

          Where to act: either a viewport coordinate or an element reference.

        - `modifiers: optional string or null`

          Optional modifier key chord to hold for the duration of this action (e.g. "shift", "ctrl+shift", "cmd+alt").

        - `tab_id: optional string or null`

          Tab to act on. Defaults to the active tab when omitted.

      - `name: "triple_click"`

      - `toolset_name: "browser"`

      - `caller: optional BetaToolUseCaller`

        Which party invoked the tool call: the model directly, or a server tool on its behalf.

    - `BetaBrowserHoverToolUseBlock object`

      - `type: "tool_use"`

        default: tool_use

      - `id: string`

        pattern: ^[a-zA-Z0-9_-]+$

      - `input: BetaBrowserHoverInput`

        Move the cursor to a coordinate or element without clicking.

        - `target: BetaBrowserClickTarget`

          Where to act: either a viewport coordinate or an element reference.

        - `tab_id: optional string or null`

          Tab to act on. Defaults to the active tab when omitted.

      - `name: "hover"`

      - `toolset_name: "browser"`

      - `caller: optional BetaToolUseCaller`

        Which party invoked the tool call: the model directly, or a server tool on its behalf.

    - `BetaBrowserLeftClickDragToolUseBlock object`

      - `type: "tool_use"`

        default: tool_use

      - `id: string`

        pattern: ^[a-zA-Z0-9_-]+$

      - `input: BetaBrowserLeftClickDragInput`

        Press at `from`, drag to `target`, release. Both must be coordinate targets.

        - `from: BetaBrowserCoordinateTarget`

          A point in the browser viewport, in viewport pixels (the same frame as a
          full-viewport screenshot).

        - `target: BetaBrowserCoordinateTarget`

          A point in the browser viewport, in viewport pixels (the same frame as a
          full-viewport screenshot).

        - `tab_id: optional string or null`

          Tab to act on. Defaults to the active tab when omitted.

      - `name: "left_click_drag"`

      - `toolset_name: "browser"`

      - `caller: optional BetaToolUseCaller`

        Which party invoked the tool call: the model directly, or a server tool on its behalf.

    - `BetaBrowserLeftMouseDownToolUseBlock object`

      - `type: "tool_use"`

        default: tool_use

      - `id: string`

        pattern: ^[a-zA-Z0-9_-]+$

      - `input: BetaBrowserLeftMouseDownInput`

        Press and hold the left mouse button at a viewport coordinate. Pair with
        left_mouse_up to perform a custom drag.

        - `target: BetaBrowserCoordinateTarget`

          A point in the browser viewport, in viewport pixels (the same frame as a
          full-viewport screenshot).

        - `tab_id: optional string or null`

          Tab to act on. Defaults to the active tab when omitted.

      - `name: "left_mouse_down"`

      - `toolset_name: "browser"`

      - `caller: optional BetaToolUseCaller`

        Which party invoked the tool call: the model directly, or a server tool on its behalf.

    - `BetaBrowserLeftMouseUpToolUseBlock object`

      - `type: "tool_use"`

        default: tool_use

      - `id: string`

        pattern: ^[a-zA-Z0-9_-]+$

      - `input: BetaBrowserLeftMouseUpInput`

        Release the left mouse button at a viewport coordinate.

        - `target: BetaBrowserCoordinateTarget`

          A point in the browser viewport, in viewport pixels (the same frame as a
          full-viewport screenshot).

        - `tab_id: optional string or null`

          Tab to act on. Defaults to the active tab when omitted.

      - `name: "left_mouse_up"`

      - `toolset_name: "browser"`

      - `caller: optional BetaToolUseCaller`

        Which party invoked the tool call: the model directly, or a server tool on its behalf.

    - `BetaBrowserMouseMoveToolUseBlock object`

      - `type: "tool_use"`

        default: tool_use

      - `id: string`

        pattern: ^[a-zA-Z0-9_-]+$

      - `input: BetaBrowserMouseMoveInput`

        Move the pointer to a viewport coordinate without clicking.

        - `target: BetaBrowserCoordinateTarget`

          A point in the browser viewport, in viewport pixels (the same frame as a
          full-viewport screenshot).

        - `tab_id: optional string or null`

          Tab to act on. Defaults to the active tab when omitted.

      - `name: "mouse_move"`

      - `toolset_name: "browser"`

      - `caller: optional BetaToolUseCaller`

        Which party invoked the tool call: the model directly, or a server tool on its behalf.

    - `BetaBrowserScrollToolUseBlock object`

      - `type: "tool_use"`

        default: tool_use

      - `id: string`

        pattern: ^[a-zA-Z0-9_-]+$

      - `input: BetaBrowserScrollInput`

        Scroll at a viewport position. `target` must be a coordinate target.

        - `scroll_direction: BetaBrowserScrollDirection`

          - `"up"`

          - `"down"`

          - `"left"`

          - `"right"`

        - `target: BetaBrowserCoordinateTarget`

          A point in the browser viewport, in viewport pixels (the same frame as a
          full-viewport screenshot).

        - `scroll_amount: optional number or null`

          Scroll-wheel notches (1–10). Default 3.

          minimum: 1, maximum: 10

        - `tab_id: optional string or null`

          Tab to act on. Defaults to the active tab when omitted.

      - `name: "scroll"`

      - `toolset_name: "browser"`

      - `caller: optional BetaToolUseCaller`

        Which party invoked the tool call: the model directly, or a server tool on its behalf.

    - `BetaBrowserTypeToolUseBlock object`

      - `type: "tool_use"`

        default: tool_use

      - `id: string`

        pattern: ^[a-zA-Z0-9_-]+$

      - `input: BetaBrowserTypeInput`

        Type a literal string at the current focus.

        - `text: string`

          The text to type.

        - `tab_id: optional string or null`

          Tab to act on. Defaults to the active tab when omitted.

      - `name: "type"`

      - `toolset_name: "browser"`

      - `caller: optional BetaToolUseCaller`

        Which party invoked the tool call: the model directly, or a server tool on its behalf.

    - `BetaBrowserKeyToolUseBlock object`

      - `type: "tool_use"`

        default: tool_use

      - `id: string`

        pattern: ^[a-zA-Z0-9_-]+$

      - `input: BetaBrowserKeyInput`

        Press a key or key chord. Use "+" to combine modifiers with a key (e.g. "ctrl+a",
        "cmd+shift+p") and space to sequence presses (e.g. "Backspace Backspace Delete").
        Common names like "Return", "Tab", "Escape", "BackSpace" are supported.

        - `text: string`

          The key, chord, or space-separated sequence to press.

        - `repeat: optional number or null`

          Number of times to repeat. Default 1.

          minimum: 1, maximum: 100

        - `tab_id: optional string or null`

          Tab to act on. Defaults to the active tab when omitted.

      - `name: "key"`

      - `toolset_name: "browser"`

      - `caller: optional BetaToolUseCaller`

        Which party invoked the tool call: the model directly, or a server tool on its behalf.

    - `BetaBrowserHoldKeyToolUseBlock object`

      - `type: "tool_use"`

        default: tool_use

      - `id: string`

        pattern: ^[a-zA-Z0-9_-]+$

      - `input: BetaBrowserHoldKeyInput`

        Hold a key or key chord down for a duration, then release it. Uses the same key
        names and "+" chord syntax as the key action.

        - `duration: number`

          Seconds to hold the key down (maximum 30).

          minimum: 0, maximum: 30

        - `text: string`

          The key or chord to hold.

        - `tab_id: optional string or null`

          Tab to act on. Defaults to the active tab when omitted.

      - `name: "hold_key"`

      - `toolset_name: "browser"`

      - `caller: optional BetaToolUseCaller`

        Which party invoked the tool call: the model directly, or a server tool on its behalf.

    - `BetaBrowserWaitToolUseBlock object`

      - `type: "tool_use"`

        default: tool_use

      - `id: string`

        pattern: ^[a-zA-Z0-9_-]+$

      - `input: BetaBrowserWaitInput`

        Pause for the given duration.

        - `duration: number`

          Seconds to wait (maximum 30).

          minimum: 0, maximum: 30

        - `tab_id: optional string or null`

          Tab to act on. Defaults to the active tab when omitted.

      - `name: "wait"`

      - `toolset_name: "browser"`

      - `caller: optional BetaToolUseCaller`

        Which party invoked the tool call: the model directly, or a server tool on its behalf.

    - `BetaBrowserJavaScriptExecToolUseBlock object`

      - `type: "tool_use"`

        default: tool_use

      - `id: string`

        pattern: ^[a-zA-Z0-9_-]+$

      - `input: BetaBrowserJavaScriptExecInput`

        Execute JavaScript in the page context and return the value of the last
        expression. The code runs with access to the DOM, `window`, and page variables.
        Write the expression you want evaluated — do NOT use `return`.

        - `text: string`

          JavaScript to execute in the page context.

        - `tab_id: optional string or null`

          Tab to act on. Defaults to the active tab when omitted.

      - `name: "javascript_exec"`

      - `toolset_name: "browser"`

      - `caller: optional BetaToolUseCaller`

        Which party invoked the tool call: the model directly, or a server tool on its behalf.

  - `BetaComputerToolUseBlock = BetaComputerKeyToolUseBlock or BetaComputerHoldKeyToolUseBlock or BetaComputerTypeToolUseBlock or 14 more`

    - `BetaComputerKeyToolUseBlock object`

      - `type: "tool_use"`

        default: tool_use

      - `id: string`

        pattern: ^[a-zA-Z0-9_-]+$

      - `input: BetaComputerKeyInput`

        Press a key or key-combination on the keyboard. Use "+" to combine modifiers with
        a key (e.g. "ctrl+s", "alt+Tab", "ctrl+shift+Escape"). Key names are
        case-insensitive; common names like "Return", "Tab", "Escape", "Up", "Down",
        "Left", "Right", "Home", "End", "Page_Up", "Page_Down", "Delete", "BackSpace" are
        supported.

        - `text: string`

          The key or key-combination to press.

        - `repeat: optional number or null`

          Number of times to repeat the key press. Default is 1.

          minimum: 1, maximum: 100

      - `name: "key"`

      - `toolset_name: "computer"`

      - `caller: optional BetaToolUseCaller`

        Which party invoked the tool call: the model directly, or a server tool on its behalf.

    - `BetaComputerHoldKeyToolUseBlock object`

      - `type: "tool_use"`

        default: tool_use

      - `id: string`

        pattern: ^[a-zA-Z0-9_-]+$

      - `input: BetaComputerHoldKeyInput`

        Hold down a key or key-combination for a specified duration. Uses the same key
        syntax as `key`.

        - `duration: number`

          Duration to hold the key, in seconds.

          maximum: 300

        - `text: string`

          The key or key-combination to hold.

      - `name: "hold_key"`

      - `toolset_name: "computer"`

      - `caller: optional BetaToolUseCaller`

        Which party invoked the tool call: the model directly, or a server tool on its behalf.

    - `BetaComputerTypeToolUseBlock object`

      - `type: "tool_use"`

        default: tool_use

      - `id: string`

        pattern: ^[a-zA-Z0-9_-]+$

      - `input: BetaComputerTypeInput`

        Type a string of text on the keyboard.

        - `text: string`

          The text to type.

      - `name: "type"`

      - `toolset_name: "computer"`

      - `caller: optional BetaToolUseCaller`

        Which party invoked the tool call: the model directly, or a server tool on its behalf.

    - `BetaComputerCursorPositionToolUseBlock object`

      - `type: "tool_use"`

        default: tool_use

      - `id: string`

        pattern: ^[a-zA-Z0-9_-]+$

      - `input: BetaComputerCursorPositionInput`

        Get the current (x, y) pixel coordinate of the cursor.

      - `name: "cursor_position"`

      - `toolset_name: "computer"`

      - `caller: optional BetaToolUseCaller`

        Which party invoked the tool call: the model directly, or a server tool on its behalf.

    - `BetaComputerMouseMoveToolUseBlock object`

      - `type: "tool_use"`

        default: tool_use

      - `id: string`

        pattern: ^[a-zA-Z0-9_-]+$

      - `input: BetaComputerMouseMoveInput`

        Move the cursor to a specified (x, y) pixel coordinate. Use this ONLY to hover
        without clicking; otherwise use a click action directly.

        - `coordinate: array of number`

          (x, y): x pixels from the left edge, y pixels from the top edge.

          minItems: 2, maxItems: 2

      - `name: "mouse_move"`

      - `toolset_name: "computer"`

      - `caller: optional BetaToolUseCaller`

        Which party invoked the tool call: the model directly, or a server tool on its behalf.

    - `BetaComputerLeftMouseDownToolUseBlock object`

      - `type: "tool_use"`

        default: tool_use

      - `id: string`

        pattern: ^[a-zA-Z0-9_-]+$

      - `input: BetaComputerLeftMouseDownInput`

        Press and hold the left mouse button at the current cursor position.

      - `name: "left_mouse_down"`

      - `toolset_name: "computer"`

      - `caller: optional BetaToolUseCaller`

        Which party invoked the tool call: the model directly, or a server tool on its behalf.

    - `BetaComputerLeftMouseUpToolUseBlock object`

      - `type: "tool_use"`

        default: tool_use

      - `id: string`

        pattern: ^[a-zA-Z0-9_-]+$

      - `input: BetaComputerLeftMouseUpInput`

        Release the left mouse button.

      - `name: "left_mouse_up"`

      - `toolset_name: "computer"`

      - `caller: optional BetaToolUseCaller`

        Which party invoked the tool call: the model directly, or a server tool on its behalf.

    - `BetaComputerLeftClickToolUseBlock object`

      - `type: "tool_use"`

        default: tool_use

      - `id: string`

        pattern: ^[a-zA-Z0-9_-]+$

      - `input: BetaComputerLeftClickInput`

        Click the left mouse button at the specified (x, y) pixel coordinate, or the
        current cursor position if `coordinate` is omitted.

        - `coordinate: optional array of number or null`

          (x, y): x pixels from the left edge, y pixels from the top edge.

          minItems: 2, maxItems: 2

        - `text: optional string or null`

          Optional key combination to hold down during this action (e.g. "ctrl", "shift", "ctrl+shift").

      - `name: "left_click"`

      - `toolset_name: "computer"`

      - `caller: optional BetaToolUseCaller`

        Which party invoked the tool call: the model directly, or a server tool on its behalf.

    - `BetaComputerLeftClickDragToolUseBlock object`

      - `type: "tool_use"`

        default: tool_use

      - `id: string`

        pattern: ^[a-zA-Z0-9_-]+$

      - `input: BetaComputerLeftClickDragInput`

        Click and drag the cursor from `start_coordinate` to `coordinate`.

        - `coordinate: array of number`

          (x, y): x pixels from the left edge, y pixels from the top edge.

          minItems: 2, maxItems: 2

        - `start_coordinate: array of number`

          (x, y): x pixels from the left edge, y pixels from the top edge.

          minItems: 2, maxItems: 2

        - `text: optional string or null`

          Optional key combination to hold down during this action (e.g. "ctrl", "shift", "ctrl+shift").

      - `name: "left_click_drag"`

      - `toolset_name: "computer"`

      - `caller: optional BetaToolUseCaller`

        Which party invoked the tool call: the model directly, or a server tool on its behalf.

    - `BetaComputerRightClickToolUseBlock object`

      - `type: "tool_use"`

        default: tool_use

      - `id: string`

        pattern: ^[a-zA-Z0-9_-]+$

      - `input: BetaComputerRightClickInput`

        Click the right mouse button at the specified (x, y) pixel coordinate, or the
        current cursor position if `coordinate` is omitted.

        - `coordinate: optional array of number or null`

          (x, y): x pixels from the left edge, y pixels from the top edge.

          minItems: 2, maxItems: 2

        - `text: optional string or null`

          Optional key combination to hold down during this action (e.g. "ctrl", "shift", "ctrl+shift").

      - `name: "right_click"`

      - `toolset_name: "computer"`

      - `caller: optional BetaToolUseCaller`

        Which party invoked the tool call: the model directly, or a server tool on its behalf.

    - `BetaComputerMiddleClickToolUseBlock object`

      - `type: "tool_use"`

        default: tool_use

      - `id: string`

        pattern: ^[a-zA-Z0-9_-]+$

      - `input: BetaComputerMiddleClickInput`

        Click the middle mouse button at the specified (x, y) pixel coordinate, or the
        current cursor position if `coordinate` is omitted.

        - `coordinate: optional array of number or null`

          (x, y): x pixels from the left edge, y pixels from the top edge.

          minItems: 2, maxItems: 2

        - `text: optional string or null`

          Optional key combination to hold down during this action (e.g. "ctrl", "shift", "ctrl+shift").

      - `name: "middle_click"`

      - `toolset_name: "computer"`

      - `caller: optional BetaToolUseCaller`

        Which party invoked the tool call: the model directly, or a server tool on its behalf.

    - `BetaComputerDoubleClickToolUseBlock object`

      - `type: "tool_use"`

        default: tool_use

      - `id: string`

        pattern: ^[a-zA-Z0-9_-]+$

      - `input: BetaComputerDoubleClickInput`

        Double-click the left mouse button at the specified (x, y) pixel coordinate, or
        the current cursor position if `coordinate` is omitted.

        - `coordinate: optional array of number or null`

          (x, y): x pixels from the left edge, y pixels from the top edge.

          minItems: 2, maxItems: 2

        - `text: optional string or null`

          Optional key combination to hold down during this action (e.g. "ctrl", "shift", "ctrl+shift").

      - `name: "double_click"`

      - `toolset_name: "computer"`

      - `caller: optional BetaToolUseCaller`

        Which party invoked the tool call: the model directly, or a server tool on its behalf.

    - `BetaComputerTripleClickToolUseBlock object`

      - `type: "tool_use"`

        default: tool_use

      - `id: string`

        pattern: ^[a-zA-Z0-9_-]+$

      - `input: BetaComputerTripleClickInput`

        Triple-click the left mouse button at the specified (x, y) pixel coordinate, or
        the current cursor position if `coordinate` is omitted.

        - `coordinate: optional array of number or null`

          (x, y): x pixels from the left edge, y pixels from the top edge.

          minItems: 2, maxItems: 2

        - `text: optional string or null`

          Optional key combination to hold down during this action (e.g. "ctrl", "shift", "ctrl+shift").

      - `name: "triple_click"`

      - `toolset_name: "computer"`

      - `caller: optional BetaToolUseCaller`

        Which party invoked the tool call: the model directly, or a server tool on its behalf.

    - `BetaComputerScrollToolUseBlock object`

      - `type: "tool_use"`

        default: tool_use

      - `id: string`

        pattern: ^[a-zA-Z0-9_-]+$

      - `input: BetaComputerScrollInput`

        Scroll the screen at the specified (x, y) pixel coordinate, or the current cursor
        position if `coordinate` is omitted. Do NOT use PageUp/PageDown to scroll.

        - `scroll_amount: number`

          Number of 'clicks' of the scroll wheel.

        - `scroll_direction: BetaComputerScrollDirection`

          - `"up"`

          - `"down"`

          - `"left"`

          - `"right"`

        - `coordinate: optional array of number or null`

          (x, y): x pixels from the left edge, y pixels from the top edge.

          minItems: 2, maxItems: 2

        - `text: optional string or null`

          Optional key combination to hold down during this action (e.g. "ctrl", "shift", "ctrl+shift").

      - `name: "scroll"`

      - `toolset_name: "computer"`

      - `caller: optional BetaToolUseCaller`

        Which party invoked the tool call: the model directly, or a server tool on its behalf.

    - `BetaComputerWaitToolUseBlock object`

      - `type: "tool_use"`

        default: tool_use

      - `id: string`

        pattern: ^[a-zA-Z0-9_-]+$

      - `input: BetaComputerWaitInput`

        Wait for a specified duration.

        - `duration: number`

          Duration to wait, in seconds.

          maximum: 300

      - `name: "wait"`

      - `toolset_name: "computer"`

      - `caller: optional BetaToolUseCaller`

        Which party invoked the tool call: the model directly, or a server tool on its behalf.

    - `BetaComputerScreenshotToolUseBlock object`

      - `type: "tool_use"`

        default: tool_use

      - `id: string`

        pattern: ^[a-zA-Z0-9_-]+$

      - `input: BetaComputerScreenshotInput`

        Take a screenshot of the screen.

      - `name: "screenshot"`

      - `toolset_name: "computer"`

      - `caller: optional BetaToolUseCaller`

        Which party invoked the tool call: the model directly, or a server tool on its behalf.

    - `BetaComputerZoomToolUseBlock object`

      - `type: "tool_use"`

        default: tool_use

      - `id: string`

        pattern: ^[a-zA-Z0-9_-]+$

      - `input: BetaComputerZoomInput`

        Take a screenshot of a rectangular region. Region coordinates are in the
        full-screenshot space (not physical display pixels). The crop is scaled up to
        fill the image budget so fine details become legible.

        - `region: array of number`

          (x0, y0, x1, y1): The region to capture.

          minItems: 4, maxItems: 4

      - `name: "zoom"`

      - `toolset_name: "computer"`

      - `caller: optional BetaToolUseCaller`

        Which party invoked the tool call: the model directly, or a server tool on its behalf.

  - `BetaToolUseBlock object`

    - `type: "tool_use"`

      default: tool_use

    - `id: string`

      pattern: ^[a-zA-Z0-9_-]+$

    - `input: map[unknown]`

    - `name: string`

      minLength: 1

    - `caller: optional BetaDirectCaller or BetaServerToolCaller or BetaServerToolCaller20260120`

      - `BetaDirectCaller object`

        Tool invocation directly from the model.

      - `BetaServerToolCaller object`

        Tool invocation generated by a server-side tool.

      - `BetaServerToolCaller20260120 object`

    - `toolset_name: optional string or null`

      For a toolset member tool_use, the toolset family.

      minLength: 1, maxLength: 64, pattern: ^[a-zA-Z0-9_-]+$

### Beta URL Image Source

- `BetaURLImageSource object`

  - `type: "url"`

  - `url: string`

### Beta URL PDF Source

- `BetaURLPDFSource object`

  - `type: "url"`

  - `url: string`

### Beta Usage

- `BetaUsage object`

  - `cache_creation: BetaCacheCreation or null`

    Breakdown of cached tokens by TTL

    - `ephemeral_1h_input_tokens: number`

      The number of input tokens used to create the 1 hour cache entry.

      default: 0, minimum: 0

    - `ephemeral_5m_input_tokens: number`

      The number of input tokens used to create the 5 minute cache entry.

      default: 0, minimum: 0

  - `cache_creation_input_tokens: number or null`

    The number of input tokens used to create the cache entry.

    minimum: 0

  - `cache_read_input_tokens: number or null`

    The number of input tokens read from the cache.

    minimum: 0

  - `fallback_credit: BetaFallbackCreditUsage or null`

    Outcome of the `fallback_credit_token` presented on this request.

    Present on every response to a non-batch request that carried a
    `fallback_credit_token`, in either redemption mode; absent otherwise (batch
    items accept and ignore the token and carry no outcome object).

    - `status: BetaFallbackCreditRedeemed or BetaFallbackCreditNotApplied`

      Whether the fallback-credit reprice was applied to this response's billing.

      A union discriminated on `type`. `redeemed`: the retry is billed as if
      the conversation had been on the retry model all along — including when the
      resulting shift is zero because there was nothing to move. `not_applied`:
      no reprice was applied; the arm's `reason` says why.

      - `BetaFallbackCreditRedeemed object`

        The reprice was applied: the retry is billed as if the conversation
        had been on the retry model all along.

        - `type: "redeemed"`

          default: redeemed

      - `BetaFallbackCreditNotApplied object`

        No reprice was applied; `reason` says why.

        - `type: "not_applied"`

          default: not_applied

        - `reason: "body_mismatch" or "continuation_excluded" or "continuation_only" or 9 more`

          Why the reprice was not applied.

          A closed enum; additions to the redemption-check vocabulary arrive as
          deliberate schema updates.

          - `"body_mismatch"`

          - `"continuation_excluded"`

          - `"continuation_only"`

          - `"expired"`

          - `"invalid_target_model"`

          - `"not_enabled"`

          - `"reprice_unavailable"`

          - `"temporarily_unavailable"`

          - `"variant_fields_present"`

          - `"wrong_organization"`

          - `"wrong_platform"`

          - `"wrong_workspace"`

        - `remove_to_redeem: optional array of string or null`

          Request fields to remove before retrying, so the retry can redeem this
          token.

          Present exactly when `reason` is `variant_fields_present` — never null,
          never an empty array; absent otherwise. Fields are named only from your own request, and only after
          the sealed variant hash matched. A served best-effort retry has already
          been billed at normal price; nothing redeems retroactively, but a corrected
          re-send inside the token's five-minute window can still redeem.

  - `inference_geo: string or null`

    The geographic region where inference was performed for this request.

  - `input_tokens: number`

    The number of input tokens which were used.

    minimum: 0

  - `iterations: BetaIterationsUsage or null`

    Per-iteration token usage breakdown.

    Each entry represents one sampling iteration, with its own input/output token counts and cache statistics, discriminated by `type`. For `message` entries (model sampling iterations, such as the turns of a server-side tool use loop), this allows you to:

    - Calculate the context window size from the last `message` entry
    - Understand token accumulation across server-side tool use loops

    A `compaction` entry reports the token usage of the compaction operation itself — the server-side request that summarizes the context being closed — NOT the size of the context that was compacted away, and its token counts can be much smaller than that closed context (for example, a compaction that closes a ~200k-token context can report only a few thousand tokens). Do not derive the context window size from a `compaction` entry, even when it is the last entry. A `compaction` entry's tokens are not included in the top-level `usage` fields. When an input-token trigger is in effect (the default — 150,000 tokens unless configured otherwise), each `compaction` entry closes a context that had reached at least that threshold, though the context can exceed it by the final iteration's output and tool results.

    - `BetaMessageIterationUsage object`

      Token usage for a sampling iteration.

      - `type: "message"`

        Usage for a sampling iteration

        default: message

      - `cache_creation: BetaCacheCreation or null`

        Breakdown of cached tokens by TTL

      - `cache_creation_input_tokens: number`

        The number of input tokens used to create the cache entry.

        default: 0, minimum: 0

      - `cache_read_input_tokens: number`

        The number of input tokens read from the cache.

        default: 0, minimum: 0

      - `input_tokens: number`

        The number of input tokens which were used.

        minimum: 0

      - `model: Model or null`

        The model that will complete your prompt.

        See [models](https://docs.anthropic.com/en/docs/models-overview) for additional details and options.

        - `"claude-opus-5-6"`

          Powerful intelligence for coding, knowledge work, and long-running agents

        - `"claude-sonnet-5-6"`

          Efficient model for coding and agents

        - `"claude-fable-5-2"`

          Built for the most ambitious work in coding, enterprise workflows, and the sciences

        - `"claude-mythos-5-2"`

          Built for the most demanding cybersecurity and life sciences research, available through verification programs

        - `"claude-haiku-5-5"`

          Fastest model for high-volume, real-time tasks

        - `"claude-sonnet-5-5"`

          Efficient model for coding and agents

        - `"claude-fable-5-1"`

          Frontier intelligence for ambitious tasks across coding, scientific discovery, and enterprise workflows

        - `"claude-opus-5-5"`

          Powerful intelligence for coding, knowledge work, and long-running agents

        - `"claude-mythos-5-1"`

          Our most capable model for cybersecurity and biology research, available through trusted access programs

        - `"claude-sonnet-5"`

          Efficient model for coding and agents

        - `"claude-fable-5"`

          Next generation of intelligence for the hardest knowledge work and coding problems

        - `"claude-mythos-5"`

          Most capable model for cybersecurity and biology research

        - `"claude-opus-5"`

          Powerful intelligence for long-running agents and coding

        - `"claude-opus-4-8"`

          Powerful intelligence for long-running agents and coding

        - `"claude-opus-4-7"`

          Powerful intelligence for long-running agents and coding

        - `"claude-opus-4-6"`

          Powerful intelligence for long-running agents and coding

        - `"claude-sonnet-4-6"`

          Best combination of speed and intelligence

        - `"claude-haiku-4-5"`

        - `"claude-haiku-4-5-20251001"`

        - `"claude-opus-4-5"`

          **Deprecated**: Will reach end-of-life on January 22, 2027. Please migrate to claude-opus-5-5. Visit https://docs.anthropic.com/en/docs/resources/model-deprecations for more information.

          Powerful intelligence for long-running agents and coding

        - `"claude-opus-4-5-20251101"`

          **Deprecated**: Will reach end-of-life on January 22, 2027. Please migrate to claude-opus-5-5. Visit https://docs.anthropic.com/en/docs/resources/model-deprecations for more information.

          Powerful intelligence for long-running agents and coding

        - `string`

      - `output_tokens: number`

        The number of output tokens which were used.

        minimum: 0

    - `BetaCompactionIterationUsage object`

      Token usage for a compaction iteration.

      - `type: "compaction"`

        Usage for a compaction iteration

        default: compaction

      - `cache_creation: BetaCacheCreation or null`

        Breakdown of cached tokens by TTL

      - `cache_creation_input_tokens: number`

        The number of input tokens used to create the cache entry.

        default: 0, minimum: 0

      - `cache_read_input_tokens: number`

        The number of input tokens read from the cache.

        default: 0, minimum: 0

      - `input_tokens: number`

        The number of input tokens which were used.

        minimum: 0

      - `output_tokens: number`

        The number of output tokens which were used.

        minimum: 0

    - `BetaAdvisorMessageIterationUsage object`

      Token usage for an advisor sub-inference iteration.

      - `type: "advisor_message"`

        Usage for an advisor sub-inference iteration

        default: advisor_message

      - `cache_creation: BetaCacheCreation or null`

        Breakdown of cached tokens by TTL

      - `cache_creation_input_tokens: number`

        The number of input tokens used to create the cache entry.

        default: 0, minimum: 0

      - `cache_read_input_tokens: number`

        The number of input tokens read from the cache.

        default: 0, minimum: 0

      - `input_tokens: number`

        The number of input tokens which were used.

        minimum: 0

      - `model: Model`

        The model that will complete your prompt.

        See [models](https://docs.anthropic.com/en/docs/models-overview) for additional details and options.

      - `output_tokens: number`

        The number of output tokens which were used.

        minimum: 0

    - `BetaFallbackMessageIterationUsage object`

      Token usage for the fallback-model attempt of a server-side fallback request.

      The terminal entry of a fallback-served turn: when a fallback hop's
      output is the returned message, the entry for the iteration that
      completed it carries this type in place of `message`. A declined hop
      and the serving hop's earlier tool-loop iterations produce `message`
      entries. Whether a fallback model served the response is signalled by
      the presence of this entry in `usage.iterations`.

      - `type: "fallback_message"`

        Usage for the fallback-model attempt that served the response

        default: fallback_message

      - `cache_creation: BetaCacheCreation or null`

        Breakdown of cached tokens by TTL

      - `cache_creation_input_tokens: number`

        The number of input tokens used to create the cache entry.

        default: 0, minimum: 0

      - `cache_read_input_tokens: number`

        The number of input tokens read from the cache.

        default: 0, minimum: 0

      - `input_tokens: number`

        The number of input tokens which were used.

        minimum: 0

      - `model: Model`

        The model that will complete your prompt.

        See [models](https://docs.anthropic.com/en/docs/models-overview) for additional details and options.

      - `output_tokens: number`

        The number of output tokens which were used.

        minimum: 0

  - `output_tokens: number`

    The number of output tokens which were used.

    minimum: 0

  - `output_tokens_details: BetaOutputTokensDetails or null`

    Breakdown of output tokens by category.

    `output_tokens` remains the inclusive, authoritative total used for billing.
    This object provides a read-only decomposition for observability — for example,
    how many of the billed output tokens were spent on internal reasoning that may
    have been summarized before being returned to you.

    - `thinking_tokens: number`

      Number of output tokens the model generated as internal reasoning, including
      the thinking-block delimiter tokens.

      Reflects the raw reasoning the model produced, not the (possibly shorter)
      summarized thinking text returned in the response body. It may differ from the model's exact
      generation count by a small number of tokens. Always ≤ `output_tokens`;
      `output_tokens - thinking_tokens` approximates the non-reasoning output.

      default: 0, minimum: 0

  - `server_tool_use: BetaServerToolUsage or null`

    The number of server tool requests.

    - `web_fetch_requests: number`

      The number of web fetch tool requests.

      default: 0, minimum: 0

    - `web_search_requests: number`

      The number of web search tool requests.

      default: 0, minimum: 0

  - `service_tier: "standard" or "priority" or "batch" or null`

    If the request used the priority, standard, or batch tier.

    - `"standard"`

    - `"priority"`

    - `"batch"`

  - `speed: "standard" or "fast" or null`

    The inference speed mode used for this request.

    - `"standard"`

    - `"fast"`

### Beta User Location

- `BetaUserLocation object`

  - `type: "approximate"`

  - `city: optional string or null`

    The city of the user.

    minLength: 1, maxLength: 255

  - `country: optional string or null`

    The two letter [ISO country code](https://en.wikipedia.org/wiki/ISO_3166-1_alpha-2) of the user.

    minLength: 2, maxLength: 2

  - `region: optional string or null`

    The region of the user.

    minLength: 1, maxLength: 255

  - `timezone: optional string or null`

    The [IANA timezone](https://nodatime.org/TimeZones) of the user.

    minLength: 1, maxLength: 255

### Beta User Message Param

- `BetaUserMessageParam object`

  - `content: BetaMessageContentParam`

    - `string`

    - `array of BetaContentBlockParam`

      - `BetaTextBlockParam object`

        - `type: "text"`

        - `text: string`

          minLength: 1

        - `cache_control: optional BetaCacheControlEphemeral or null`

          Create a cache control breakpoint at this content block.

          - `type: "ephemeral"`

          - `ttl: optional "5m" or "1h"`

            The time-to-live for the cache control breakpoint.

            This may be one the following values:

            - `5m`: 5 minutes
            - `1h`: 1 hour

            Defaults to `5m`. See [prompt caching pricing](https://platform.claude.com/docs/en/build-with-claude/prompt-caching?sdk=http) for details.

            - `"5m"`

            - `"1h"`

        - `citations: optional array of BetaTextCitationParam or null`

          - `BetaCitationCharLocationParam object`

            - `type: "char_location"`

            - `cited_text: string`

            - `document_index: number`

              minimum: 0

            - `document_title: string or null`

              minLength: 1, maxLength: 500

            - `end_char_index: number`

            - `start_char_index: number`

              minimum: 0

          - `BetaCitationPageLocationParam object`

            - `type: "page_location"`

            - `cited_text: string`

            - `document_index: number`

              minimum: 0

            - `document_title: string or null`

              minLength: 1, maxLength: 500

            - `end_page_number: number`

            - `start_page_number: number`

              minimum: 1

          - `BetaCitationContentBlockLocationParam object`

            - `type: "content_block_location"`

            - `cited_text: string`

              The full text of the cited block range, concatenated.

              Always equals the contents of `content[start_block_index:end_block_index]` joined together. The text block is the minimal citable unit; this field is never a substring of a single block. Not counted toward output tokens, and not counted toward input tokens when sent back in subsequent turns.

            - `document_index: number`

              minimum: 0

            - `document_title: string or null`

              minLength: 1, maxLength: 500

            - `end_block_index: number`

              Exclusive 0-based end index of the cited block range in the source's `content` array.

              Always greater than `start_block_index`; a single-block citation has `end_block_index = start_block_index + 1`.

            - `start_block_index: number`

              0-based index of the first cited block in the source's `content` array.

              minimum: 0

          - `BetaCitationWebSearchResultLocationParam object`

            - `type: "web_search_result_location"`

            - `cited_text: string`

            - `encrypted_index: string`

            - `title: string or null`

              minLength: 1, maxLength: 512

            - `url: string`

              minLength: 1

          - `BetaCitationSearchResultLocationParam object`

            - `type: "search_result_location"`

            - `cited_text: string`

              The full text of the cited block range, concatenated.

              Always equals the contents of `content[start_block_index:end_block_index]` joined together. The text block is the minimal citable unit; this field is never a substring of a single block. Not counted toward output tokens, and not counted toward input tokens when sent back in subsequent turns.

            - `end_block_index: number`

              Exclusive 0-based end index of the cited block range in the source's `content` array.

              Always greater than `start_block_index`; a single-block citation has `end_block_index = start_block_index + 1`.

            - `search_result_index: number`

              0-based index of the cited search result among all `search_result` content blocks in the request, in the order they appear across messages and tool results.

              Counted separately from `document_index`; server-side web search results are not included in this count.

              minimum: 0

            - `source: string`

            - `start_block_index: number`

              0-based index of the first cited block in the source's `content` array.

              minimum: 0

            - `title: string or null`

      - `BetaImageBlockParam object`

        - `type: "image"`

        - `source: BetaBase64ImageSource or BetaURLImageSource or BetaFileImageSource`

          - `BetaBase64ImageSource object`

            - `type: "base64"`

            - `data: string`

              format: byte

            - `media_type: "image/jpeg" or "image/png" or "image/gif" or "image/webp"`

              - `"image/jpeg"`

              - `"image/png"`

              - `"image/gif"`

              - `"image/webp"`

          - `BetaURLImageSource object`

            - `type: "url"`

            - `url: string`

          - `BetaFileImageSource object`

            - `type: "file"`

            - `file_id: string`

        - `cache_control: optional BetaCacheControlEphemeral or null`

          Create a cache control breakpoint at this content block.

        - `transformations: optional BetaImageTransformationsParam or null`

          Configures the transformations the server applies to this image before the model observes it. Each key names a condition the server transforms images for; its value selects the transformation applied. Omitted keys keep their default behavior, and an empty object is equivalent to omitting the field.

          - `oversized_image: optional "downsize" or "error"`

            What the server does when this image exceeds the model's maximum image size. `"downsize"` (the default) scales the image down to fit, which changes the dimensions the model observes without telling you. `"error"` instead rejects the request with a 400 error naming the image's dimensions and the largest dimensions that fit, so you can scale the image deliberately — your image is never silently scaled down.

            - `"downsize"`

            - `"error"`

      - `BetaRequestDocumentBlock object`

        - `type: "document"`

        - `source: BetaBase64PDFSource or BetaPlainTextSource or BetaContentBlockSource or 2 more`

          - `BetaBase64PDFSource object`

            - `type: "base64"`

            - `data: string`

              format: byte

            - `media_type: "application/pdf"`

          - `BetaPlainTextSource object`

            - `type: "text"`

            - `data: string`

            - `media_type: "text/plain"`

          - `BetaContentBlockSource object`

            - `type: "content"`

            - `content: string or array of BetaContentBlockSourceContent`

              - `string`

              - `BetaContentBlockSourceContent = array of BetaContentBlockSourceContent`

                - `BetaTextBlockParam object`

                - `BetaImageBlockParam object`

          - `BetaURLPDFSource object`

            - `type: "url"`

            - `url: string`

          - `BetaFileDocumentSource object`

            - `type: "file"`

            - `file_id: string`

        - `cache_control: optional BetaCacheControlEphemeral or null`

          Create a cache control breakpoint at this content block.

        - `citations: optional BetaCitationsConfigParam or null`

          - `enabled: optional boolean`

        - `context: optional string or null`

          minLength: 1

        - `title: optional string or null`

          minLength: 1, maxLength: 500

      - `BetaSearchResultBlockParam object`

        - `type: "search_result"`

        - `content: array of BetaTextBlockParam`

          - `type: "text"`

          - `text: string`

            minLength: 1

          - `cache_control: optional BetaCacheControlEphemeral or null`

            Create a cache control breakpoint at this content block.

          - `citations: optional array of BetaTextCitationParam or null`

        - `source: string`

        - `title: string`

        - `cache_control: optional BetaCacheControlEphemeral or null`

          Create a cache control breakpoint at this content block.

        - `citations: optional BetaCitationsConfigParam`

      - `BetaThinkingBlockParam object`

        - `type: "thinking"`

        - `signature: string`

          The `signature` value of this thinking block, exactly as returned by the API in a previous response. Used to verify that the block was generated by Claude.

          Thinking blocks must be passed back unmodified and in their original order; a modified block results in a 400 `invalid_request_error`.

        - `thinking: string`

          The `thinking` text of this block as returned by the API.

      - `BetaRedactedThinkingBlockParam object`

        - `type: "redacted_thinking"`

        - `data: string`

          The `data` value of this redacted thinking block, exactly as returned by the API in a previous response. Opaque and encrypted; pass it back unchanged.

      - `BetaToolUseBlockParam object`

        - `type: "tool_use"`

        - `id: string`

          pattern: ^[a-zA-Z0-9_-]+$

        - `input: map[unknown]`

        - `name: string`

          minLength: 1, maxLength: 200

        - `cache_control: optional BetaCacheControlEphemeral or null`

          Create a cache control breakpoint at this content block.

        - `caller: optional BetaDirectCaller or BetaServerToolCaller or BetaServerToolCaller20260120`

          - `BetaDirectCaller object`

            Tool invocation directly from the model.

            - `type: "direct"`

          - `BetaServerToolCaller object`

            Tool invocation generated by a server-side tool.

            - `type: "code_execution_20250825"`

            - `tool_id: string`

              pattern: ^srvtoolu_[a-zA-Z0-9_]+$

          - `BetaServerToolCaller20260120 object`

            - `type: "code_execution_20260120"`

            - `tool_id: string`

              pattern: ^srvtoolu_[a-zA-Z0-9_]+$

        - `toolset_name: optional string or null`

          For a toolset member tool_use, the toolset family this member belongs to.

          minLength: 1, maxLength: 64, pattern: ^[a-zA-Z0-9_-]+$

      - `BetaToolResultBlockParam object`

        - `type: "tool_result"`

        - `tool_use_id: string`

          pattern: ^[a-zA-Z0-9_-]+$

        - `cache_control: optional BetaCacheControlEphemeral or null`

          Create a cache control breakpoint at this content block.

        - `content: optional string or array of BetaTextBlockParam or BetaImageBlockParam or BetaSearchResultBlockParam or 3 more`

          - `string`

          - `array of BetaTextBlockParam or BetaImageBlockParam or BetaSearchResultBlockParam or 3 more`

            - `BetaTextBlockParam object`

            - `BetaImageBlockParam object`

            - `BetaSearchResultBlockParam object`

            - `BetaRequestDocumentBlock object`

            - `BetaToolReferenceBlockParam object`

              Tool reference block that can be included in tool_result content.

              - `type: "tool_reference"`

              - `tool_name: string`

                minLength: 1, maxLength: 256, pattern: ^[a-zA-Z0-9_-]{1,256}$

              - `cache_control: optional BetaCacheControlEphemeral or null`

                Create a cache control breakpoint at this content block.

            - `BetaBrowserStateBlockParam object`

              The caller's browser state after a browser toolset member call —
              the full inventory of open tabs, which tab is active, and any side
              effects (tabs opened, download state changes) the call produced.

              At most one per `tool_result`, only on a non-error result answering a
              browser toolset member `tool_use`. The server renders the
              model-visible text from it; the model never sees the raw fields.

              - `type: "browser_state"`

              - `tabs: array of BetaBrowserStateTabEntry`

                All tabs open in the browser after this call — the full inventory, not a delta. May be empty. Whenever non-empty, exactly one entry carries `active: true`.

                maxItems: 100

                - `tab_id: string`

                  The caller-assigned identifier for this tab, unique within the inventory.

                  minLength: 1, maxLength: 4096, pattern: ^[^\x00-\x1f\x7f-\x9f\u2028\u2029]*$

                - `title: string`

                  The title of the page the tab is showing. May be empty.

                  maxLength: 4096, pattern: ^[^\x00-\x1f\x7f-\x9f\u2028\u2029]*$

                - `url: string`

                  The URL of the page the tab is showing. May be empty.

                  maxLength: 4096, pattern: ^[^\x00-\x1f\x7f-\x9f\u2028\u2029]*$

                - `active: optional boolean`

                  Whether this tab is the active tab after this call. Whenever `tabs` is non-empty, exactly one entry is marked `active: true`.

              - `cache_control: optional BetaCacheControlEphemeral or null`

                Create a cache control breakpoint at this content block.

              - `state_changes: optional array of BetaBrowserStateChange or null`

                Tabs opened and download state changes during this call. "Nothing to report" is expressed by omitting the field, never by an empty list.

                minItems: 1, maxItems: 200

                - `BetaBrowserStateChangeTabOpened object`

                  A tab this call's execution opened that remains open at its end —
                  the creation delta of the `tabs` inventory, not an event log.

                  Carries only the `tab_id`; the tab's `title` and `url` live on its
                  `tabs` entry, which must include the same `tab_id`. A tab opened
                  during a failed call gets no deferred `tab_opened`; it simply appears
                  in the next result's `tabs` inventory.

                  - `type: "tab_opened"`

                  - `tab_id: string`

                    The `tab_id` of the opened tab, present in `tabs`.

                    minLength: 1, maxLength: 4096, pattern: ^[^\x00-\x1f\x7f-\x9f\u2028\u2029]*$

                - `BetaBrowserStateChangeDownloadStarted object`

                  A file download that started during this call.

                  - `type: "download_started"`

                  - `download_id: string`

                    The caller-assigned identifier for this download, stable across the state changes reporting it.

                    minLength: 1, maxLength: 4096, pattern: ^[^\x00-\x1f\x7f-\x9f\u2028\u2029]*$

                  - `url: string`

                    The final post-redirect URL the download was served from.

                    maxLength: 4096, pattern: ^[^\x00-\x1f\x7f-\x9f\u2028\u2029]*$

                - `BetaBrowserStateChangeDownloadCompleted object`

                  A file download that finished during this call, reported with the
                  same `download_id` as its `download_started` — or without a prior
                  `download_started`, when the download finished during the call that
                  started it (at most one state change per `download_id` per result).

                  - `type: "download_completed"`

                  - `download_id: string`

                    The caller-assigned identifier for this download, stable across the state changes reporting it.

                    minLength: 1, maxLength: 4096, pattern: ^[^\x00-\x1f\x7f-\x9f\u2028\u2029]*$

                  - `url: string`

                    The final post-redirect URL the download was served from.

                    maxLength: 4096, pattern: ^[^\x00-\x1f\x7f-\x9f\u2028\u2029]*$

                  - `path: optional string or null`

                    Where the executor saved the file, on the executor's filesystem. Only included when another tool in the same environment can read the file at that path.

                    maxLength: 4096, pattern: ^[^\x00-\x1f\x7f-\x9f\u2028\u2029]*$

                  - `size_bytes: optional number or null`

                    The completed download's size.

                    minimum: 0

                - `BetaBrowserStateChangeDownloadFailed object`

                  A file download that failed — or was cancelled — during this call.

                  - `type: "download_failed"`

                  - `download_id: string`

                    The caller-assigned identifier for this download, stable across the state changes reporting it.

                    minLength: 1, maxLength: 4096, pattern: ^[^\x00-\x1f\x7f-\x9f\u2028\u2029]*$

                  - `url: string`

                    The final post-redirect URL the download was served from.

                    maxLength: 4096, pattern: ^[^\x00-\x1f\x7f-\x9f\u2028\u2029]*$

                  - `error: optional string or null`

                    The failure or cancellation detail, when known.

                    maxLength: 4096, pattern: ^[^\x00-\x1f\x7f-\x9f\u2028\u2029]*$

        - `is_error: optional boolean`

        - `status: optional "running" or "completed" or "failed"`

          The state of the tool call after this result. `running` keeps the call open, so that later `user` messages can send more results for it. `running` works only for a call to a custom tool that the request defines, and only when the model made that call directly, not from code execution. The request must then declare the `wait_20261101` tool. `completed` and `failed` end the call, and `failed` means the same as `is_error: true`. `status` and `is_error` cannot be sent together. Without `status`, the call ends as `failed` if `is_error` is true, and as `completed` otherwise.

          - `"running"`

          - `"completed"`

          - `"failed"`

        - `toolset_name: optional string or null`

          For a toolset member tool_result, the toolset family of the paired tool_use.

          minLength: 1, maxLength: 64, pattern: ^[a-zA-Z0-9_-]+$

      - `BetaServerToolUseBlockParam object`

        - `type: "server_tool_use"`

        - `id: string`

          pattern: ^srvtoolu_[a-zA-Z0-9_]+$

        - `input: map[unknown]`

        - `name: "advisor" or "web_search" or "web_fetch" or 5 more`

          - `"advisor"`

          - `"web_search"`

          - `"web_fetch"`

          - `"code_execution"`

          - `"bash_code_execution"`

          - `"text_editor_code_execution"`

          - `"tool_search_tool_regex"`

          - `"tool_search_tool_bm25"`

        - `cache_control: optional BetaCacheControlEphemeral or null`

          Create a cache control breakpoint at this content block.

        - `caller: optional BetaDirectCaller or BetaServerToolCaller or BetaServerToolCaller20260120`

          - `BetaDirectCaller object`

            Tool invocation directly from the model.

          - `BetaServerToolCaller object`

            Tool invocation generated by a server-side tool.

          - `BetaServerToolCaller20260120 object`

      - `BetaWebSearchToolResultBlockParam object`

        - `type: "web_search_tool_result"`

        - `content: BetaWebSearchToolResultBlockParamContent`

          - `ResultBlock = array of BetaWebSearchResultBlockParam`

            - `type: "web_search_result"`

            - `encrypted_content: string`

            - `title: string`

            - `url: string`

            - `page_age: optional string or null`

          - `BetaWebSearchToolRequestErrorObject object`

            - `type: "web_search_tool_result_error"`

            - `error_code: BetaWebSearchToolResultErrorCode`

              - `"invalid_tool_input"`

              - `"unavailable"`

              - `"max_uses_exceeded"`

              - `"too_many_requests"`

              - `"query_too_long"`

              - `"request_too_large"`

        - `tool_use_id: string`

          pattern: ^srvtoolu_[a-zA-Z0-9_]+$

        - `cache_control: optional BetaCacheControlEphemeral or null`

          Create a cache control breakpoint at this content block.

        - `caller: optional BetaDirectCaller or BetaServerToolCaller or BetaServerToolCaller20260120`

          - `BetaDirectCaller object`

            Tool invocation directly from the model.

          - `BetaServerToolCaller object`

            Tool invocation generated by a server-side tool.

          - `BetaServerToolCaller20260120 object`

      - `BetaWebFetchToolResultBlockParam object`

        - `type: "web_fetch_tool_result"`

        - `content: BetaWebFetchToolResultErrorBlockParam or BetaWebFetchBlockParam`

          - `BetaWebFetchToolResultErrorBlockParam object`

            - `type: "web_fetch_tool_result_error"`

            - `error_code: BetaWebFetchToolResultErrorCode`

              - `"invalid_tool_input"`

              - `"url_too_long"`

              - `"url_not_allowed"`

              - `"url_not_in_prior_context"`

              - `"url_not_accessible"`

              - `"unsupported_content_type"`

              - `"too_many_requests"`

              - `"max_uses_exceeded"`

              - `"unavailable"`

              - `"content_too_large"`

          - `BetaWebFetchBlockParam object`

            - `type: "web_fetch_result"`

            - `content: BetaRequestDocumentBlock`

            - `url: string`

              Fetched content URL

            - `retrieved_at: optional string or null`

              ISO 8601 timestamp when the content was retrieved

        - `tool_use_id: string`

          pattern: ^srvtoolu_[a-zA-Z0-9_]+$

        - `cache_control: optional BetaCacheControlEphemeral or null`

          Create a cache control breakpoint at this content block.

        - `caller: optional BetaDirectCaller or BetaServerToolCaller or BetaServerToolCaller20260120`

          - `BetaDirectCaller object`

            Tool invocation directly from the model.

          - `BetaServerToolCaller object`

            Tool invocation generated by a server-side tool.

          - `BetaServerToolCaller20260120 object`

      - `BetaAdvisorToolResultBlockParam object`

        - `type: "advisor_tool_result"`

        - `content: BetaAdvisorToolResultErrorParam or BetaAdvisorResultBlockParam or BetaAdvisorRedactedResultBlockParam`

          - `BetaAdvisorToolResultErrorParam object`

            - `type: "advisor_tool_result_error"`

            - `error_code: "max_uses_exceeded" or "prompt_too_long" or "too_many_requests" or 4 more`

              - `"max_uses_exceeded"`

              - `"prompt_too_long"`

              - `"too_many_requests"`

              - `"overloaded"`

              - `"unavailable"`

              - `"execution_time_exceeded"`

              - `"model_not_found"`

          - `BetaAdvisorResultBlockParam object`

            - `type: "advisor_result"`

            - `text: string`

            - `stop_reason: optional string or null`

          - `BetaAdvisorRedactedResultBlockParam object`

            - `type: "advisor_redacted_result"`

            - `encrypted_content: string`

              Opaque blob produced by a prior response; must be round-tripped verbatim.

            - `stop_reason: optional string or null`

        - `tool_use_id: string`

          pattern: ^srvtoolu_[a-zA-Z0-9_]+$

        - `cache_control: optional BetaCacheControlEphemeral or null`

          Create a cache control breakpoint at this content block.

      - `BetaCodeExecutionToolResultBlockParam object`

        - `type: "code_execution_tool_result"`

        - `content: BetaCodeExecutionToolResultBlockParamContent`

          - `BetaCodeExecutionToolResultErrorParam object`

            - `type: "code_execution_tool_result_error"`

            - `error_code: BetaCodeExecutionToolResultErrorCode`

              - `"invalid_tool_input"`

              - `"unavailable"`

              - `"too_many_requests"`

              - `"execution_time_exceeded"`

          - `BetaCodeExecutionResultBlockParam object`

            - `type: "code_execution_result"`

            - `content: array of BetaCodeExecutionOutputBlockParam`

              - `type: "code_execution_output"`

              - `file_id: string`

            - `return_code: number`

            - `stderr: string`

            - `stdout: string`

          - `BetaEncryptedCodeExecutionResultBlockParam object`

            The output and exit code of Python code that Claude ran with the code execution tool, with standard output in encrypted form, sent back in a later request.

            - `type: "encrypted_code_execution_result"`

            - `content: array of BetaCodeExecutionOutputBlockParam`

              - `type: "code_execution_output"`

              - `file_id: string`

            - `encrypted_stdout: string`

            - `return_code: number`

            - `stderr: string`

        - `tool_use_id: string`

          pattern: ^srvtoolu_[a-zA-Z0-9_]+$

        - `cache_control: optional BetaCacheControlEphemeral or null`

          Create a cache control breakpoint at this content block.

      - `BetaBashCodeExecutionToolResultBlockParam object`

        - `type: "bash_code_execution_tool_result"`

        - `content: BetaBashCodeExecutionToolResultErrorParam or BetaBashCodeExecutionResultBlockParam`

          - `BetaBashCodeExecutionToolResultErrorParam object`

            - `type: "bash_code_execution_tool_result_error"`

            - `error_code: "invalid_tool_input" or "unavailable" or "too_many_requests" or 2 more`

              - `"invalid_tool_input"`

              - `"unavailable"`

              - `"too_many_requests"`

              - `"execution_time_exceeded"`

              - `"output_file_too_large"`

          - `BetaBashCodeExecutionResultBlockParam object`

            - `type: "bash_code_execution_result"`

            - `content: array of BetaBashCodeExecutionOutputBlockParam`

              - `type: "bash_code_execution_output"`

              - `file_id: string`

            - `return_code: number`

            - `stderr: string`

            - `stdout: string`

        - `tool_use_id: string`

          pattern: ^srvtoolu_[a-zA-Z0-9_]+$

        - `cache_control: optional BetaCacheControlEphemeral or null`

          Create a cache control breakpoint at this content block.

      - `BetaTextEditorCodeExecutionToolResultBlockParam object`

        - `type: "text_editor_code_execution_tool_result"`

        - `content: BetaTextEditorCodeExecutionToolResultErrorParam or BetaTextEditorCodeExecutionViewResultBlockParam or BetaTextEditorCodeExecutionCreateResultBlockParam or BetaTextEditorCodeExecutionStrReplaceResultBlockParam`

          - `BetaTextEditorCodeExecutionToolResultErrorParam object`

            - `type: "text_editor_code_execution_tool_result_error"`

            - `error_code: "invalid_tool_input" or "unavailable" or "too_many_requests" or 2 more`

              - `"invalid_tool_input"`

              - `"unavailable"`

              - `"too_many_requests"`

              - `"execution_time_exceeded"`

              - `"file_not_found"`

            - `error_message: optional string or null`

          - `BetaTextEditorCodeExecutionViewResultBlockParam object`

            - `type: "text_editor_code_execution_view_result"`

            - `content: string`

            - `file_type: "text" or "image" or "pdf"`

              - `"text"`

              - `"image"`

              - `"pdf"`

            - `num_lines: optional number or null`

            - `start_line: optional number or null`

            - `total_lines: optional number or null`

          - `BetaTextEditorCodeExecutionCreateResultBlockParam object`

            - `type: "text_editor_code_execution_create_result"`

            - `is_file_update: boolean`

          - `BetaTextEditorCodeExecutionStrReplaceResultBlockParam object`

            - `type: "text_editor_code_execution_str_replace_result"`

            - `lines: optional array of string or null`

            - `new_lines: optional number or null`

            - `new_start: optional number or null`

            - `old_lines: optional number or null`

            - `old_start: optional number or null`

        - `tool_use_id: string`

          pattern: ^srvtoolu_[a-zA-Z0-9_]+$

        - `cache_control: optional BetaCacheControlEphemeral or null`

          Create a cache control breakpoint at this content block.

      - `BetaToolSearchToolResultBlockParam object`

        - `type: "tool_search_tool_result"`

        - `content: BetaToolSearchToolResultErrorParam or BetaToolSearchToolSearchResultBlockParam`

          - `BetaToolSearchToolResultErrorParam object`

            - `type: "tool_search_tool_result_error"`

            - `error_code: "invalid_tool_input" or "unavailable" or "too_many_requests" or "execution_time_exceeded"`

              - `"invalid_tool_input"`

              - `"unavailable"`

              - `"too_many_requests"`

              - `"execution_time_exceeded"`

            - `error_message: optional string or null`

          - `BetaToolSearchToolSearchResultBlockParam object`

            - `type: "tool_search_tool_search_result"`

            - `tool_references: array of BetaToolReferenceBlockParam`

              - `type: "tool_reference"`

              - `tool_name: string`

                minLength: 1, maxLength: 256, pattern: ^[a-zA-Z0-9_-]{1,256}$

              - `cache_control: optional BetaCacheControlEphemeral or null`

                Create a cache control breakpoint at this content block.

        - `tool_use_id: string`

          pattern: ^srvtoolu_[a-zA-Z0-9_]+$

        - `cache_control: optional BetaCacheControlEphemeral or null`

          Create a cache control breakpoint at this content block.

      - `BetaMCPToolUseBlockParam object`

        - `type: "mcp_tool_use"`

        - `id: string`

          pattern: ^[a-zA-Z0-9_-]+$

        - `input: map[unknown]`

        - `name: string`

        - `server_name: string`

          The name of the MCP server

        - `cache_control: optional BetaCacheControlEphemeral or null`

          Create a cache control breakpoint at this content block.

      - `BetaRequestMCPToolResultBlockParam object`

        - `type: "mcp_tool_result"`

        - `tool_use_id: string`

          pattern: ^[a-zA-Z0-9_-]+$

        - `cache_control: optional BetaCacheControlEphemeral or null`

          Create a cache control breakpoint at this content block.

        - `content: optional string or array of BetaMCPToolResultContentParam`

          - `string`

          - `BetaMCPToolResultBlockParamContent = array of BetaMCPToolResultContentParam`

            - `BetaTextBlockParam object`

            - `BetaMCPToolResultImageBlockParam object`

              An image from an MCP tool's result, sent back from an earlier response.

              - `type: "image"`

              - `source: BetaBase64ImageSource`

                The image's media type and base64 data.

                - `BetaBase64ImageSource object`

              - `transformations: optional BetaImageTransformationsParam or null`

                Configures the transformations the server applies to this image before the model observes it.

        - `is_error: optional boolean`

      - `BetaContainerUploadBlockParam object`

        A content block that represents a file to be uploaded to the container
        Files uploaded via this block will be available in the container's input directory.

        - `type: "container_upload"`

        - `file_id: string`

        - `cache_control: optional BetaCacheControlEphemeral or null`

          Create a cache control breakpoint at this content block.

      - `BetaCompactionBlockParam object`

        A compaction block containing summary of previous context.

        Users should round-trip these blocks from responses to subsequent requests
        to maintain context across compaction boundaries.

        When content is None, the block represents a failed compaction. The server
        treats these as no-ops. Empty string content is not allowed.

        - `type: "compaction"`

        - `cache_control: optional BetaCacheControlEphemeral or null`

          Create a cache control breakpoint at this content block.

        - `content: optional string or null`

          Summary of previously compacted content, or null if compaction failed

        - `encrypted_content: optional string or null`

          Opaque metadata from prior compaction, to be round-tripped verbatim

        - `signature: optional string or null`

          The block's signature as returned, to be sent back verbatim

        - `tool_changes: optional array of BetaRequestToolAdditionBlock or BetaRequestToolRemovalBlock or null`

          The tool changes of the compacted range, as the server returned them on this block: the `tool_addition` and `tool_removal` entries that take the request's `tools` to the tool set in effect at the end of the range. Send them back unchanged with the block.

          - `BetaRequestToolAdditionBlock object`

            Mid-conversation directive to make a tool available.

            `tool` is a reference to a tool (or MCP toolset) declared in the
            request's `tools`. Under the `inline-tools-2026-09-15` beta it may
            instead be a reference to a tool defined earlier in `messages`, or a
            `tool_definition` object that carries an inline tool definition in
            `definition` (the same object a `tools` entry holds). An `mcp_toolset`
            definition also requires `mcp-client-2026-09-15` or a later MCP beta. The tool is
            offered to the model from this point in the conversation onward.

            - `type: "tool_addition"`

            - `tool: BetaToolChangeToolReference or BetaToolChangeMCPToolReference or BetaToolChangeMCPToolsetReference or BetaToolChangeToolDefinitionParam`

              - `BetaToolChangeToolReference object`

                Reference to a single tool, by the name the model uses to call it: a
                tool declared in `tools` or defined by an earlier `tool_addition`
                block. Does not accept the composed `{server}_{name}` form the server
                assigns to MCP-resolved tools; use `mcp_tool_reference` or
                `mcp_toolset_reference` for those.

                - `type: "tool_reference"`

                - `name: string`

                  pattern: ^[a-zA-Z0-9_-]{1,128}$

              - `BetaToolChangeMCPToolReference object`

                Reference to a single MCP tool by its server and remote name; the
                same `server_name`/`name` pair `mcp_tool_use` carries.

                - `type: "mcp_tool_reference"`

                - `name: string`

                - `server_name: string`

              - `BetaToolChangeMCPToolsetReference object`

                Reference to every tool in the named MCP server's toolset.

                - `type: "mcp_toolset_reference"`

                - `server_name: string`

              - `BetaToolChangeToolDefinitionParam object`

                A tool defined by value: `definition` is a `tools` entry (any kind
                `tools` accepts, an MCP toolset included). An `mcp_toolset` given here
                also requires `mcp-client-2026-09-15` or a later MCP beta.

                - `type: "tool_definition"`

                - `definition: BetaToolUnion`

                  - `BetaTool object`

                    - `type: optional "custom" or null`

                    - `input_schema: object`

                      [JSON schema](https://json-schema.org/draft/2020-12) for this tool's input.

                      This defines the shape of the `input` that your tool accepts and that the model will produce.

                      - `type: "object"`

                      - `properties: optional map[unknown] or null`

                      - `required: optional array of string or null`

                    - `name: string`

                      Name of the tool.

                      This is how the tool will be called by the model and in `tool_use` blocks.

                      minLength: 1, maxLength: 128, pattern: ^[a-zA-Z0-9_-]{1,128}$

                    - `allowed_callers: optional array of "direct" or "code_execution_20250825" or "code_execution_20260120" or "code_execution_20260521"`

                      - `"direct"`

                      - `"code_execution_20250825"`

                      - `"code_execution_20260120"`

                      - `"code_execution_20260521"`

                    - `cache_control: optional BetaCacheControlEphemeral or null`

                      Create a cache control breakpoint at this content block.

                    - `defer_loading: optional boolean`

                      If true, tool will not be included in initial system prompt. Only loaded when returned via tool_reference from tool search.

                    - `description: optional string`

                      Description of what this tool does.

                      Tool descriptions should be as detailed as possible. The more information that the model has about what the tool is and how to use it, the better it will perform. You can use natural language descriptions to reinforce important aspects of the tool input JSON schema.

                    - `eager_input_streaming: optional boolean or null`

                      Enable eager input streaming for this tool. When true, tool input parameters will be streamed incrementally as they are generated, and types will be inferred on-the-fly rather than buffering the full JSON output. When false, streaming is disabled for this tool even if the fine-grained-tool-streaming beta is active. When null (default), uses the default behavior based on beta headers.

                    - `input_examples: optional array of map[unknown]`

                    - `strict: optional boolean`

                      When true, guarantees schema validation on tool names and inputs

                  - `BetaToolBash20241022 object`

                    - `type: "bash_20241022"`

                    - `name: "bash"`

                      Name of the tool.

                      This is how the tool will be called by the model and in `tool_use` blocks.

                    - `allowed_callers: optional array of "direct" or "code_execution_20250825" or "code_execution_20260120" or "code_execution_20260521"`

                      - `"direct"`

                      - `"code_execution_20250825"`

                      - `"code_execution_20260120"`

                      - `"code_execution_20260521"`

                    - `cache_control: optional BetaCacheControlEphemeral or null`

                      Create a cache control breakpoint at this content block.

                    - `defer_loading: optional boolean`

                      If true, tool will not be included in initial system prompt. Only loaded when returned via tool_reference from tool search.

                    - `input_examples: optional array of map[unknown]`

                    - `strict: optional boolean`

                      When true, guarantees schema validation on tool names and inputs

                  - `BetaToolBash20250124 object`

                    - `type: "bash_20250124"`

                    - `name: "bash"`

                      Name of the tool.

                      This is how the tool will be called by the model and in `tool_use` blocks.

                    - `allowed_callers: optional array of "direct" or "code_execution_20250825" or "code_execution_20260120" or "code_execution_20260521"`

                      - `"direct"`

                      - `"code_execution_20250825"`

                      - `"code_execution_20260120"`

                      - `"code_execution_20260521"`

                    - `cache_control: optional BetaCacheControlEphemeral or null`

                      Create a cache control breakpoint at this content block.

                    - `defer_loading: optional boolean`

                      If true, tool will not be included in initial system prompt. Only loaded when returned via tool_reference from tool search.

                    - `input_examples: optional array of map[unknown]`

                    - `strict: optional boolean`

                      When true, guarantees schema validation on tool names and inputs

                  - `BetaCodeExecutionTool20250522 object`

                    - `type: "code_execution_20250522"`

                    - `name: "code_execution"`

                      Name of the tool.

                      This is how the tool will be called by the model and in `tool_use` blocks.

                    - `allowed_callers: optional array of "direct" or "code_execution_20250825" or "code_execution_20260120" or "code_execution_20260521"`

                      - `"direct"`

                      - `"code_execution_20250825"`

                      - `"code_execution_20260120"`

                      - `"code_execution_20260521"`

                    - `cache_control: optional BetaCacheControlEphemeral or null`

                      Create a cache control breakpoint at this content block.

                    - `defer_loading: optional boolean`

                      If true, tool will not be included in initial system prompt. Only loaded when returned via tool_reference from tool search.

                    - `strict: optional boolean`

                      When true, guarantees schema validation on tool names and inputs

                  - `BetaCodeExecutionTool20250825 object`

                    - `type: "code_execution_20250825"`

                    - `name: "code_execution"`

                      Name of the tool.

                      This is how the tool will be called by the model and in `tool_use` blocks.

                    - `allowed_callers: optional array of "direct" or "code_execution_20250825" or "code_execution_20260120" or "code_execution_20260521"`

                      - `"direct"`

                      - `"code_execution_20250825"`

                      - `"code_execution_20260120"`

                      - `"code_execution_20260521"`

                    - `cache_control: optional BetaCacheControlEphemeral or null`

                      Create a cache control breakpoint at this content block.

                    - `defer_loading: optional boolean`

                      If true, tool will not be included in initial system prompt. Only loaded when returned via tool_reference from tool search.

                    - `strict: optional boolean`

                      When true, guarantees schema validation on tool names and inputs

                  - `BetaCodeExecutionTool20260120 object`

                    A `tools` entry for the code execution tool, version `code_execution_20260120`. It adds REPL state persistence to version `code_execution_20250825`.

                    REPL state persistence applies with programmatic tool calling. With it, the Python interpreter state, such as variable bindings, persists across requests that reuse the container.

                    See the [code execution tool guide](https://platform.claude.com/docs/en/agents-and-tools/tool-use/code-execution-tool?sdk=http#tool-versions) to learn what each tool version adds.

                    - `type: "code_execution_20260120"`

                    - `name: "code_execution"`

                      Name of the tool.

                      This is how the tool will be called by the model and in `tool_use` blocks.

                    - `allowed_callers: optional array of "direct" or "code_execution_20250825" or "code_execution_20260120" or "code_execution_20260521"`

                      - `"direct"`

                      - `"code_execution_20250825"`

                      - `"code_execution_20260120"`

                      - `"code_execution_20260521"`

                    - `cache_control: optional BetaCacheControlEphemeral or null`

                      Create a cache control breakpoint at this content block.

                    - `defer_loading: optional boolean`

                      If true, tool will not be included in initial system prompt. Only loaded when returned via tool_reference from tool search.

                    - `strict: optional boolean`

                      When true, guarantees schema validation on tool names and inputs

                  - `BetaCodeExecutionTool20260521 object`

                    Code execution tool with REPL state persistence.

                    - `type: "code_execution_20260521"`

                    - `name: "code_execution"`

                      Name of the tool.

                      This is how the tool will be called by the model and in `tool_use` blocks.

                    - `allowed_callers: optional array of "direct" or "code_execution_20250825" or "code_execution_20260120" or "code_execution_20260521"`

                      - `"direct"`

                      - `"code_execution_20250825"`

                      - `"code_execution_20260120"`

                      - `"code_execution_20260521"`

                    - `cache_control: optional BetaCacheControlEphemeral or null`

                      Create a cache control breakpoint at this content block.

                    - `defer_loading: optional boolean`

                      If true, tool will not be included in initial system prompt. Only loaded when returned via tool_reference from tool search.

                    - `strict: optional boolean`

                      When true, guarantees schema validation on tool names and inputs

                  - `BetaBrowserToolset20260801 object`

                    The browser toolset: a single `tools[]` entry (carrying no
                    `name`) that declares the browser tool family. The model is served
                    the family's tool with any members disabled via `configs` removed
                    from its schema.

                    - `type: "browser_toolset_20260801"`

                    - `cache_control: optional BetaCacheControlEphemeral or null`

                      Create a cache control breakpoint at this content block.

                    - `configs: optional BetaBrowserToolsetConfigs or null`

                      Sparse per-member overrides, keyed by member name. Absent, null, and {} are equivalent; a member's defaults apply wherever its key is absent.

                      - `type: optional BetaBrowserTypeConfig or null`

                        `type`'s config overrides.

                        - `defer_loading: optional boolean or null`

                          Defer loading for this member. Must resolve to the same value on every enabled member of the toolset.

                        - `enabled: optional boolean or null`

                          Whether this member is offered to the model. Default is per member, per the toolset's documentation. A member whose enabled resolves false is withheld from the served schema.

                      - `close_tab: optional BetaBrowserCloseTabConfig or null`

                        `close_tab`'s config overrides.

                        - `defer_loading: optional boolean or null`

                          Defer loading for this member. Must resolve to the same value on every enabled member of the toolset.

                        - `enabled: optional boolean or null`

                          Whether this member is offered to the model. Default is per member, per the toolset's documentation. A member whose enabled resolves false is withheld from the served schema.

                      - `double_click: optional BetaBrowserDoubleClickConfig or null`

                        `double_click`'s config overrides.

                        - `defer_loading: optional boolean or null`

                          Defer loading for this member. Must resolve to the same value on every enabled member of the toolset.

                        - `enabled: optional boolean or null`

                          Whether this member is offered to the model. Default is per member, per the toolset's documentation. A member whose enabled resolves false is withheld from the served schema.

                      - `file_upload: optional BetaBrowserFileUploadConfig or null`

                        `file_upload`'s config overrides.

                        - `defer_loading: optional boolean or null`

                          Defer loading for this member. Must resolve to the same value on every enabled member of the toolset.

                        - `enabled: optional boolean or null`

                          Whether this member is offered to the model. Default is per member, per the toolset's documentation. A member whose enabled resolves false is withheld from the served schema.

                      - `find: optional BetaBrowserFindConfig or null`

                        `find`'s config overrides.

                        - `defer_loading: optional boolean or null`

                          Defer loading for this member. Must resolve to the same value on every enabled member of the toolset.

                        - `enabled: optional boolean or null`

                          Whether this member is offered to the model. Default is per member, per the toolset's documentation. A member whose enabled resolves false is withheld from the served schema.

                      - `form_input: optional BetaBrowserFormInputConfig or null`

                        `form_input`'s config overrides.

                        - `defer_loading: optional boolean or null`

                          Defer loading for this member. Must resolve to the same value on every enabled member of the toolset.

                        - `enabled: optional boolean or null`

                          Whether this member is offered to the model. Default is per member, per the toolset's documentation. A member whose enabled resolves false is withheld from the served schema.

                      - `get_page_text: optional BetaBrowserGetPageTextConfig or null`

                        `get_page_text`'s config overrides.

                        - `defer_loading: optional boolean or null`

                          Defer loading for this member. Must resolve to the same value on every enabled member of the toolset.

                        - `enabled: optional boolean or null`

                          Whether this member is offered to the model. Default is per member, per the toolset's documentation. A member whose enabled resolves false is withheld from the served schema.

                      - `hold_key: optional BetaBrowserHoldKeyConfig or null`

                        `hold_key`'s config overrides.

                        - `defer_loading: optional boolean or null`

                          Defer loading for this member. Must resolve to the same value on every enabled member of the toolset.

                        - `enabled: optional boolean or null`

                          Whether this member is offered to the model. Default is per member, per the toolset's documentation. A member whose enabled resolves false is withheld from the served schema.

                      - `hover: optional BetaBrowserHoverConfig or null`

                        `hover`'s config overrides.

                        - `defer_loading: optional boolean or null`

                          Defer loading for this member. Must resolve to the same value on every enabled member of the toolset.

                        - `enabled: optional boolean or null`

                          Whether this member is offered to the model. Default is per member, per the toolset's documentation. A member whose enabled resolves false is withheld from the served schema.

                      - `javascript_exec: optional BetaBrowserJavaScriptExecConfig or null`

                        `javascript_exec`'s config overrides.

                        - `defer_loading: optional boolean or null`

                          Defer loading for this member. Must resolve to the same value on every enabled member of the toolset.

                        - `enabled: optional boolean or null`

                          Whether this member is offered to the model. Default is per member, per the toolset's documentation. A member whose enabled resolves false is withheld from the served schema.

                      - `key: optional BetaBrowserKeyConfig or null`

                        `key`'s config overrides.

                        - `defer_loading: optional boolean or null`

                          Defer loading for this member. Must resolve to the same value on every enabled member of the toolset.

                        - `enabled: optional boolean or null`

                          Whether this member is offered to the model. Default is per member, per the toolset's documentation. A member whose enabled resolves false is withheld from the served schema.

                      - `left_click: optional BetaBrowserLeftClickConfig or null`

                        `left_click`'s config overrides.

                        - `defer_loading: optional boolean or null`

                          Defer loading for this member. Must resolve to the same value on every enabled member of the toolset.

                        - `enabled: optional boolean or null`

                          Whether this member is offered to the model. Default is per member, per the toolset's documentation. A member whose enabled resolves false is withheld from the served schema.

                      - `left_click_drag: optional BetaBrowserLeftClickDragConfig or null`

                        `left_click_drag`'s config overrides.

                        - `defer_loading: optional boolean or null`

                          Defer loading for this member. Must resolve to the same value on every enabled member of the toolset.

                        - `enabled: optional boolean or null`

                          Whether this member is offered to the model. Default is per member, per the toolset's documentation. A member whose enabled resolves false is withheld from the served schema.

                      - `left_mouse_down: optional BetaBrowserLeftMouseDownConfig or null`

                        `left_mouse_down`'s config overrides.

                        - `defer_loading: optional boolean or null`

                          Defer loading for this member. Must resolve to the same value on every enabled member of the toolset.

                        - `enabled: optional boolean or null`

                          Whether this member is offered to the model. Default is per member, per the toolset's documentation. A member whose enabled resolves false is withheld from the served schema.

                      - `left_mouse_up: optional BetaBrowserLeftMouseUpConfig or null`

                        `left_mouse_up`'s config overrides.

                        - `defer_loading: optional boolean or null`

                          Defer loading for this member. Must resolve to the same value on every enabled member of the toolset.

                        - `enabled: optional boolean or null`

                          Whether this member is offered to the model. Default is per member, per the toolset's documentation. A member whose enabled resolves false is withheld from the served schema.

                      - `list_tabs: optional BetaBrowserListTabsConfig or null`

                        `list_tabs`'s config overrides.

                        - `defer_loading: optional boolean or null`

                          Defer loading for this member. Must resolve to the same value on every enabled member of the toolset.

                        - `enabled: optional boolean or null`

                          Whether this member is offered to the model. Default is per member, per the toolset's documentation. A member whose enabled resolves false is withheld from the served schema.

                      - `middle_click: optional BetaBrowserMiddleClickConfig or null`

                        `middle_click`'s config overrides.

                        - `defer_loading: optional boolean or null`

                          Defer loading for this member. Must resolve to the same value on every enabled member of the toolset.

                        - `enabled: optional boolean or null`

                          Whether this member is offered to the model. Default is per member, per the toolset's documentation. A member whose enabled resolves false is withheld from the served schema.

                      - `mouse_move: optional BetaBrowserMouseMoveConfig or null`

                        `mouse_move`'s config overrides.

                        - `defer_loading: optional boolean or null`

                          Defer loading for this member. Must resolve to the same value on every enabled member of the toolset.

                        - `enabled: optional boolean or null`

                          Whether this member is offered to the model. Default is per member, per the toolset's documentation. A member whose enabled resolves false is withheld from the served schema.

                      - `navigate: optional BetaBrowserNavigateConfig or null`

                        `navigate`'s config overrides.

                        - `defer_loading: optional boolean or null`

                          Defer loading for this member. Must resolve to the same value on every enabled member of the toolset.

                        - `enabled: optional boolean or null`

                          Whether this member is offered to the model. Default is per member, per the toolset's documentation. A member whose enabled resolves false is withheld from the served schema.

                      - `new_tab: optional BetaBrowserNewTabConfig or null`

                        `new_tab`'s config overrides.

                        - `defer_loading: optional boolean or null`

                          Defer loading for this member. Must resolve to the same value on every enabled member of the toolset.

                        - `enabled: optional boolean or null`

                          Whether this member is offered to the model. Default is per member, per the toolset's documentation. A member whose enabled resolves false is withheld from the served schema.

                      - `read_console: optional BetaBrowserReadConsoleConfig or null`

                        `read_console`'s config overrides.

                        - `defer_loading: optional boolean or null`

                          Defer loading for this member. Must resolve to the same value on every enabled member of the toolset.

                        - `enabled: optional boolean or null`

                          Whether this member is offered to the model. Default is per member, per the toolset's documentation. A member whose enabled resolves false is withheld from the served schema.

                      - `read_network: optional BetaBrowserReadNetworkConfig or null`

                        `read_network`'s config overrides.

                        - `defer_loading: optional boolean or null`

                          Defer loading for this member. Must resolve to the same value on every enabled member of the toolset.

                        - `enabled: optional boolean or null`

                          Whether this member is offered to the model. Default is per member, per the toolset's documentation. A member whose enabled resolves false is withheld from the served schema.

                      - `read_page: optional BetaBrowserReadPageConfig or null`

                        `read_page`'s config overrides.

                        - `defer_loading: optional boolean or null`

                          Defer loading for this member. Must resolve to the same value on every enabled member of the toolset.

                        - `enabled: optional boolean or null`

                          Whether this member is offered to the model. Default is per member, per the toolset's documentation. A member whose enabled resolves false is withheld from the served schema.

                      - `right_click: optional BetaBrowserRightClickConfig or null`

                        `right_click`'s config overrides.

                        - `defer_loading: optional boolean or null`

                          Defer loading for this member. Must resolve to the same value on every enabled member of the toolset.

                        - `enabled: optional boolean or null`

                          Whether this member is offered to the model. Default is per member, per the toolset's documentation. A member whose enabled resolves false is withheld from the served schema.

                      - `screenshot: optional BetaBrowserScreenshotConfig or null`

                        `screenshot`'s config overrides.

                        - `defer_loading: optional boolean or null`

                          Defer loading for this member. Must resolve to the same value on every enabled member of the toolset.

                        - `enabled: optional boolean or null`

                          Whether this member is offered to the model. Default is per member, per the toolset's documentation. A member whose enabled resolves false is withheld from the served schema.

                      - `scroll: optional BetaBrowserScrollConfig or null`

                        `scroll`'s config overrides.

                        - `defer_loading: optional boolean or null`

                          Defer loading for this member. Must resolve to the same value on every enabled member of the toolset.

                        - `enabled: optional boolean or null`

                          Whether this member is offered to the model. Default is per member, per the toolset's documentation. A member whose enabled resolves false is withheld from the served schema.

                      - `scroll_to: optional BetaBrowserScrollToConfig or null`

                        `scroll_to`'s config overrides.

                        - `defer_loading: optional boolean or null`

                          Defer loading for this member. Must resolve to the same value on every enabled member of the toolset.

                        - `enabled: optional boolean or null`

                          Whether this member is offered to the model. Default is per member, per the toolset's documentation. A member whose enabled resolves false is withheld from the served schema.

                      - `switch_tab: optional BetaBrowserSwitchTabConfig or null`

                        `switch_tab`'s config overrides.

                        - `defer_loading: optional boolean or null`

                          Defer loading for this member. Must resolve to the same value on every enabled member of the toolset.

                        - `enabled: optional boolean or null`

                          Whether this member is offered to the model. Default is per member, per the toolset's documentation. A member whose enabled resolves false is withheld from the served schema.

                      - `triple_click: optional BetaBrowserTripleClickConfig or null`

                        `triple_click`'s config overrides.

                        - `defer_loading: optional boolean or null`

                          Defer loading for this member. Must resolve to the same value on every enabled member of the toolset.

                        - `enabled: optional boolean or null`

                          Whether this member is offered to the model. Default is per member, per the toolset's documentation. A member whose enabled resolves false is withheld from the served schema.

                      - `wait: optional BetaBrowserWaitConfig or null`

                        `wait`'s config overrides.

                        - `defer_loading: optional boolean or null`

                          Defer loading for this member. Must resolve to the same value on every enabled member of the toolset.

                        - `enabled: optional boolean or null`

                          Whether this member is offered to the model. Default is per member, per the toolset's documentation. A member whose enabled resolves false is withheld from the served schema.

                      - `zoom: optional BetaBrowserZoomConfig or null`

                        `zoom`'s config overrides.

                        - `defer_loading: optional boolean or null`

                          Defer loading for this member. Must resolve to the same value on every enabled member of the toolset.

                        - `enabled: optional boolean or null`

                          Whether this member is offered to the model. Default is per member, per the toolset's documentation. A member whose enabled resolves false is withheld from the served schema.

                  - `BetaToolComputerUse20241022 object`

                    - `type: "computer_20241022"`

                    - `display_height_px: number`

                      The height of the display in pixels.

                      minimum: 1

                    - `display_width_px: number`

                      The width of the display in pixels.

                      minimum: 1

                    - `name: "computer"`

                      Name of the tool.

                      This is how the tool will be called by the model and in `tool_use` blocks.

                    - `allowed_callers: optional array of "direct" or "code_execution_20250825" or "code_execution_20260120" or "code_execution_20260521"`

                      - `"direct"`

                      - `"code_execution_20250825"`

                      - `"code_execution_20260120"`

                      - `"code_execution_20260521"`

                    - `cache_control: optional BetaCacheControlEphemeral or null`

                      Create a cache control breakpoint at this content block.

                    - `defer_loading: optional boolean`

                      If true, tool will not be included in initial system prompt. Only loaded when returned via tool_reference from tool search.

                    - `display_number: optional number or null`

                      The X11 display number (e.g. 0, 1) for the display.

                      minimum: 0

                    - `input_examples: optional array of map[unknown]`

                    - `strict: optional boolean`

                      When true, guarantees schema validation on tool names and inputs

                  - `BetaMemoryTool20250818 object`

                    - `type: "memory_20250818"`

                    - `name: "memory"`

                      Name of the tool.

                      This is how the tool will be called by the model and in `tool_use` blocks.

                    - `allowed_callers: optional array of "direct" or "code_execution_20250825" or "code_execution_20260120" or "code_execution_20260521"`

                      - `"direct"`

                      - `"code_execution_20250825"`

                      - `"code_execution_20260120"`

                      - `"code_execution_20260521"`

                    - `cache_control: optional BetaCacheControlEphemeral or null`

                      Create a cache control breakpoint at this content block.

                    - `defer_loading: optional boolean`

                      If true, tool will not be included in initial system prompt. Only loaded when returned via tool_reference from tool search.

                    - `input_examples: optional array of map[unknown]`

                    - `strict: optional boolean`

                      When true, guarantees schema validation on tool names and inputs

                  - `BetaToolComputerUse20250124 object`

                    - `type: "computer_20250124"`

                    - `display_height_px: number`

                      The height of the display in pixels.

                      minimum: 1

                    - `display_width_px: number`

                      The width of the display in pixels.

                      minimum: 1

                    - `name: "computer"`

                      Name of the tool.

                      This is how the tool will be called by the model and in `tool_use` blocks.

                    - `allowed_callers: optional array of "direct" or "code_execution_20250825" or "code_execution_20260120" or "code_execution_20260521"`

                      - `"direct"`

                      - `"code_execution_20250825"`

                      - `"code_execution_20260120"`

                      - `"code_execution_20260521"`

                    - `cache_control: optional BetaCacheControlEphemeral or null`

                      Create a cache control breakpoint at this content block.

                    - `defer_loading: optional boolean`

                      If true, tool will not be included in initial system prompt. Only loaded when returned via tool_reference from tool search.

                    - `display_number: optional number or null`

                      The X11 display number (e.g. 0, 1) for the display.

                      minimum: 0

                    - `input_examples: optional array of map[unknown]`

                    - `strict: optional boolean`

                      When true, guarantees schema validation on tool names and inputs

                  - `BetaToolTextEditor20241022 object`

                    - `type: "text_editor_20241022"`

                    - `name: "str_replace_editor"`

                      Name of the tool.

                      This is how the tool will be called by the model and in `tool_use` blocks.

                    - `allowed_callers: optional array of "direct" or "code_execution_20250825" or "code_execution_20260120" or "code_execution_20260521"`

                      - `"direct"`

                      - `"code_execution_20250825"`

                      - `"code_execution_20260120"`

                      - `"code_execution_20260521"`

                    - `cache_control: optional BetaCacheControlEphemeral or null`

                      Create a cache control breakpoint at this content block.

                    - `defer_loading: optional boolean`

                      If true, tool will not be included in initial system prompt. Only loaded when returned via tool_reference from tool search.

                    - `input_examples: optional array of map[unknown]`

                    - `strict: optional boolean`

                      When true, guarantees schema validation on tool names and inputs

                  - `BetaToolComputerUse20251124 object`

                    - `type: "computer_20251124"`

                    - `display_height_px: number`

                      The height of the display in pixels.

                      minimum: 1

                    - `display_width_px: number`

                      The width of the display in pixels.

                      minimum: 1

                    - `name: "computer"`

                      Name of the tool.

                      This is how the tool will be called by the model and in `tool_use` blocks.

                    - `allowed_callers: optional array of "direct" or "code_execution_20250825" or "code_execution_20260120" or "code_execution_20260521"`

                      - `"direct"`

                      - `"code_execution_20250825"`

                      - `"code_execution_20260120"`

                      - `"code_execution_20260521"`

                    - `cache_control: optional BetaCacheControlEphemeral or null`

                      Create a cache control breakpoint at this content block.

                    - `defer_loading: optional boolean`

                      If true, tool will not be included in initial system prompt. Only loaded when returned via tool_reference from tool search.

                    - `display_number: optional number or null`

                      The X11 display number (e.g. 0, 1) for the display.

                      minimum: 0

                    - `enable_zoom: optional boolean`

                      Whether to enable an action to take a zoomed-in screenshot of the screen.

                    - `input_examples: optional array of map[unknown]`

                    - `strict: optional boolean`

                      When true, guarantees schema validation on tool names and inputs

                  - `BetaComputerToolset20260801 object`

                    The computer toolset: a single `tools[]` entry (carrying no
                    `name`) that declares the computer tool family. The model is
                    served the family's tool with any members disabled via `configs`
                    removed from its schema. Every member is enabled by default, zoom
                    included. The single-tool options `display_number` and
                    `enable_zoom` are not fields of a toolset entry — it carries only
                    `type`, `configs`, and `cache_control`; zoom is controlled
                    via `configs.zoom.enabled`.

                    - `type: "computer_toolset_20260801"`

                    - `cache_control: optional BetaCacheControlEphemeral or null`

                      Create a cache control breakpoint at this content block.

                    - `configs: optional BetaComputerToolsetConfigs or null`

                      Sparse per-member overrides, keyed by member name. Absent, null, and {} are equivalent; a member's defaults apply wherever its key is absent.

                      - `type: optional BetaComputerTypeConfig or null`

                        `type`'s config overrides.

                        - `defer_loading: optional boolean or null`

                          Defer loading for this member. Must resolve to the same value on every enabled member of the toolset.

                        - `enabled: optional boolean or null`

                          Whether this member is offered to the model. Default is per member, per the toolset's documentation. A member whose enabled resolves false is withheld from the served schema.

                      - `cursor_position: optional BetaComputerCursorPositionConfig or null`

                        `cursor_position`'s config overrides.

                        - `defer_loading: optional boolean or null`

                          Defer loading for this member. Must resolve to the same value on every enabled member of the toolset.

                        - `enabled: optional boolean or null`

                          Whether this member is offered to the model. Default is per member, per the toolset's documentation. A member whose enabled resolves false is withheld from the served schema.

                      - `double_click: optional BetaComputerDoubleClickConfig or null`

                        `double_click`'s config overrides.

                        - `defer_loading: optional boolean or null`

                          Defer loading for this member. Must resolve to the same value on every enabled member of the toolset.

                        - `enabled: optional boolean or null`

                          Whether this member is offered to the model. Default is per member, per the toolset's documentation. A member whose enabled resolves false is withheld from the served schema.

                      - `hold_key: optional BetaComputerHoldKeyConfig or null`

                        `hold_key`'s config overrides.

                        - `defer_loading: optional boolean or null`

                          Defer loading for this member. Must resolve to the same value on every enabled member of the toolset.

                        - `enabled: optional boolean or null`

                          Whether this member is offered to the model. Default is per member, per the toolset's documentation. A member whose enabled resolves false is withheld from the served schema.

                      - `key: optional BetaComputerKeyConfig or null`

                        `key`'s config overrides.

                        - `defer_loading: optional boolean or null`

                          Defer loading for this member. Must resolve to the same value on every enabled member of the toolset.

                        - `enabled: optional boolean or null`

                          Whether this member is offered to the model. Default is per member, per the toolset's documentation. A member whose enabled resolves false is withheld from the served schema.

                      - `left_click: optional BetaComputerLeftClickConfig or null`

                        `left_click`'s config overrides.

                        - `defer_loading: optional boolean or null`

                          Defer loading for this member. Must resolve to the same value on every enabled member of the toolset.

                        - `enabled: optional boolean or null`

                          Whether this member is offered to the model. Default is per member, per the toolset's documentation. A member whose enabled resolves false is withheld from the served schema.

                      - `left_click_drag: optional BetaComputerLeftClickDragConfig or null`

                        `left_click_drag`'s config overrides.

                        - `defer_loading: optional boolean or null`

                          Defer loading for this member. Must resolve to the same value on every enabled member of the toolset.

                        - `enabled: optional boolean or null`

                          Whether this member is offered to the model. Default is per member, per the toolset's documentation. A member whose enabled resolves false is withheld from the served schema.

                      - `left_mouse_down: optional BetaComputerLeftMouseDownConfig or null`

                        `left_mouse_down`'s config overrides.

                        - `defer_loading: optional boolean or null`

                          Defer loading for this member. Must resolve to the same value on every enabled member of the toolset.

                        - `enabled: optional boolean or null`

                          Whether this member is offered to the model. Default is per member, per the toolset's documentation. A member whose enabled resolves false is withheld from the served schema.

                      - `left_mouse_up: optional BetaComputerLeftMouseUpConfig or null`

                        `left_mouse_up`'s config overrides.

                        - `defer_loading: optional boolean or null`

                          Defer loading for this member. Must resolve to the same value on every enabled member of the toolset.

                        - `enabled: optional boolean or null`

                          Whether this member is offered to the model. Default is per member, per the toolset's documentation. A member whose enabled resolves false is withheld from the served schema.

                      - `middle_click: optional BetaComputerMiddleClickConfig or null`

                        `middle_click`'s config overrides.

                        - `defer_loading: optional boolean or null`

                          Defer loading for this member. Must resolve to the same value on every enabled member of the toolset.

                        - `enabled: optional boolean or null`

                          Whether this member is offered to the model. Default is per member, per the toolset's documentation. A member whose enabled resolves false is withheld from the served schema.

                      - `mouse_move: optional BetaComputerMouseMoveConfig or null`

                        `mouse_move`'s config overrides.

                        - `defer_loading: optional boolean or null`

                          Defer loading for this member. Must resolve to the same value on every enabled member of the toolset.

                        - `enabled: optional boolean or null`

                          Whether this member is offered to the model. Default is per member, per the toolset's documentation. A member whose enabled resolves false is withheld from the served schema.

                      - `right_click: optional BetaComputerRightClickConfig or null`

                        `right_click`'s config overrides.

                        - `defer_loading: optional boolean or null`

                          Defer loading for this member. Must resolve to the same value on every enabled member of the toolset.

                        - `enabled: optional boolean or null`

                          Whether this member is offered to the model. Default is per member, per the toolset's documentation. A member whose enabled resolves false is withheld from the served schema.

                      - `screenshot: optional BetaComputerScreenshotConfig or null`

                        `screenshot`'s config overrides.

                        - `defer_loading: optional boolean or null`

                          Defer loading for this member. Must resolve to the same value on every enabled member of the toolset.

                        - `enabled: optional boolean or null`

                          Whether this member is offered to the model. Default is per member, per the toolset's documentation. A member whose enabled resolves false is withheld from the served schema.

                      - `scroll: optional BetaComputerScrollConfig or null`

                        `scroll`'s config overrides.

                        - `defer_loading: optional boolean or null`

                          Defer loading for this member. Must resolve to the same value on every enabled member of the toolset.

                        - `enabled: optional boolean or null`

                          Whether this member is offered to the model. Default is per member, per the toolset's documentation. A member whose enabled resolves false is withheld from the served schema.

                      - `triple_click: optional BetaComputerTripleClickConfig or null`

                        `triple_click`'s config overrides.

                        - `defer_loading: optional boolean or null`

                          Defer loading for this member. Must resolve to the same value on every enabled member of the toolset.

                        - `enabled: optional boolean or null`

                          Whether this member is offered to the model. Default is per member, per the toolset's documentation. A member whose enabled resolves false is withheld from the served schema.

                      - `wait: optional BetaComputerWaitConfig or null`

                        `wait`'s config overrides.

                        - `defer_loading: optional boolean or null`

                          Defer loading for this member. Must resolve to the same value on every enabled member of the toolset.

                        - `enabled: optional boolean or null`

                          Whether this member is offered to the model. Default is per member, per the toolset's documentation. A member whose enabled resolves false is withheld from the served schema.

                      - `zoom: optional BetaComputerZoomConfig or null`

                        `zoom`'s config overrides.

                        - `defer_loading: optional boolean or null`

                          Defer loading for this member. Must resolve to the same value on every enabled member of the toolset.

                        - `enabled: optional boolean or null`

                          Whether this member is offered to the model. Default is per member, per the toolset's documentation. A member whose enabled resolves false is withheld from the served schema.

                  - `BetaToolTextEditor20250124 object`

                    - `type: "text_editor_20250124"`

                    - `name: "str_replace_editor"`

                      Name of the tool.

                      This is how the tool will be called by the model and in `tool_use` blocks.

                    - `allowed_callers: optional array of "direct" or "code_execution_20250825" or "code_execution_20260120" or "code_execution_20260521"`

                      - `"direct"`

                      - `"code_execution_20250825"`

                      - `"code_execution_20260120"`

                      - `"code_execution_20260521"`

                    - `cache_control: optional BetaCacheControlEphemeral or null`

                      Create a cache control breakpoint at this content block.

                    - `defer_loading: optional boolean`

                      If true, tool will not be included in initial system prompt. Only loaded when returned via tool_reference from tool search.

                    - `input_examples: optional array of map[unknown]`

                    - `strict: optional boolean`

                      When true, guarantees schema validation on tool names and inputs

                  - `BetaToolTextEditor20250429 object`

                    - `type: "text_editor_20250429"`

                    - `name: "str_replace_based_edit_tool"`

                      Name of the tool.

                      This is how the tool will be called by the model and in `tool_use` blocks.

                    - `allowed_callers: optional array of "direct" or "code_execution_20250825" or "code_execution_20260120" or "code_execution_20260521"`

                      - `"direct"`

                      - `"code_execution_20250825"`

                      - `"code_execution_20260120"`

                      - `"code_execution_20260521"`

                    - `cache_control: optional BetaCacheControlEphemeral or null`

                      Create a cache control breakpoint at this content block.

                    - `defer_loading: optional boolean`

                      If true, tool will not be included in initial system prompt. Only loaded when returned via tool_reference from tool search.

                    - `input_examples: optional array of map[unknown]`

                    - `strict: optional boolean`

                      When true, guarantees schema validation on tool names and inputs

                  - `BetaToolTextEditor20250728 object`

                    - `type: "text_editor_20250728"`

                    - `name: "str_replace_based_edit_tool"`

                      Name of the tool.

                      This is how the tool will be called by the model and in `tool_use` blocks.

                    - `allowed_callers: optional array of "direct" or "code_execution_20250825" or "code_execution_20260120" or "code_execution_20260521"`

                      - `"direct"`

                      - `"code_execution_20250825"`

                      - `"code_execution_20260120"`

                      - `"code_execution_20260521"`

                    - `cache_control: optional BetaCacheControlEphemeral or null`

                      Create a cache control breakpoint at this content block.

                    - `defer_loading: optional boolean`

                      If true, tool will not be included in initial system prompt. Only loaded when returned via tool_reference from tool search.

                    - `input_examples: optional array of map[unknown]`

                    - `max_characters: optional number or null`

                      Maximum number of characters to display when viewing a file. If not specified, defaults to displaying the full file.

                      minimum: 1

                    - `strict: optional boolean`

                      When true, guarantees schema validation on tool names and inputs

                  - `BetaWebSearchTool20250305 object`

                    - `type: "web_search_20250305"`

                    - `name: "web_search"`

                      Name of the tool.

                      This is how the tool will be called by the model and in `tool_use` blocks.

                    - `allowed_callers: optional array of "direct" or "code_execution_20250825" or "code_execution_20260120" or "code_execution_20260521"`

                      - `"direct"`

                      - `"code_execution_20250825"`

                      - `"code_execution_20260120"`

                      - `"code_execution_20260521"`

                    - `allowed_domains: optional array of string or null`

                      If provided, only these domains will be included in results. Cannot be used alongside `blocked_domains`.

                    - `blocked_domains: optional array of string or null`

                      If provided, these domains will never appear in results. Cannot be used alongside `allowed_domains`.

                    - `cache_control: optional BetaCacheControlEphemeral or null`

                      Create a cache control breakpoint at this content block.

                    - `defer_loading: optional boolean`

                      If true, tool will not be included in initial system prompt. Only loaded when returned via tool_reference from tool search.

                    - `max_uses: optional number or null`

                      Maximum number of times the tool can be used in the API request.

                      minimum: 1

                    - `strict: optional boolean`

                      When true, guarantees schema validation on tool names and inputs

                    - `user_location: optional BetaUserLocation or null`

                      Parameters for the user's location. Used to provide more relevant search results.

                      - `type: "approximate"`

                      - `city: optional string or null`

                        The city of the user.

                        minLength: 1, maxLength: 255

                      - `country: optional string or null`

                        The two letter [ISO country code](https://en.wikipedia.org/wiki/ISO_3166-1_alpha-2) of the user.

                        minLength: 2, maxLength: 2

                      - `region: optional string or null`

                        The region of the user.

                        minLength: 1, maxLength: 255

                      - `timezone: optional string or null`

                        The [IANA timezone](https://nodatime.org/TimeZones) of the user.

                        minLength: 1, maxLength: 255

                  - `BetaWebFetchTool20250910 object`

                    - `type: "web_fetch_20250910"`

                    - `name: "web_fetch"`

                      Name of the tool.

                      This is how the tool will be called by the model and in `tool_use` blocks.

                    - `allowed_callers: optional array of "direct" or "code_execution_20250825" or "code_execution_20260120" or "code_execution_20260521"`

                      - `"direct"`

                      - `"code_execution_20250825"`

                      - `"code_execution_20260120"`

                      - `"code_execution_20260521"`

                    - `allowed_domains: optional array of string or null`

                      List of domains to allow fetching from

                    - `blocked_domains: optional array of string or null`

                      List of domains to block fetching from

                    - `cache_control: optional BetaCacheControlEphemeral or null`

                      Create a cache control breakpoint at this content block.

                    - `citations: optional BetaCitationsConfigParam or null`

                      Citations configuration for fetched documents. Citations are disabled by default.

                    - `defer_loading: optional boolean`

                      If true, tool will not be included in initial system prompt. Only loaded when returned via tool_reference from tool search.

                    - `max_content_tokens: optional number or null`

                      Maximum number of tokens used by including web page text content in the context. The limit is approximate and does not apply to binary content such as PDFs.

                      minimum: 1

                    - `max_uses: optional number or null`

                      Maximum number of times the tool can be used in the API request.

                      minimum: 1

                    - `strict: optional boolean`

                      When true, guarantees schema validation on tool names and inputs

                    - `url_sources: optional BetaWebFetchURLSources or null`

                      Which sources contribute to the set of URLs the tool may fetch. Omitted means every source.

                      - `client_tool_results: optional BetaWebFetchURLSourceAll or BetaWebFetchURLSourceNone or BetaWebFetchURLSourceOnly or BetaWebFetchURLSourceExcept`

                        Which client tools' results contribute fetchable URLs: "all", "none", or an only or except list of client tool names from tools[].

                        - `BetaWebFetchURLSourceAll object`

                          The `url_sources` variant under which a source contributes in
                          full: every result of the tool filter's source, or all user input.

                          - `type: "all"`

                        - `BetaWebFetchURLSourceNone object`

                          The `url_sources` variant under which a source contributes nothing:
                          no result of the tool filter's source, or no user input.

                          - `type: "none"`

                        - `BetaWebFetchURLSourceOnly object`

                          The tool filter variant under which only the named tools' results
                          contribute.

                          - `type: "only"`

                          - `tools: array of BetaWebFetchURLSourceToolReference`

                            - `type: "tool_reference"`

                            - `name: string`

                        - `BetaWebFetchURLSourceExcept object`

                          The tool filter variant under which every result but the named
                          tools' contributes.

                          - `type: "except"`

                          - `tools: array of BetaWebFetchURLSourceToolReference`

                            - `type: "tool_reference"`

                            - `name: string`

                      - `server_tool_results: optional BetaWebFetchURLSourceAll or BetaWebFetchURLSourceNone or BetaWebFetchURLSourceOnly or BetaWebFetchURLSourceExcept`

                        Which server tools' results contribute fetchable URLs: "all", "none", or an only or except list of server tool names from tools[]; only web_search and web_fetch results ever contribute.

                        - `BetaWebFetchURLSourceAll object`

                          The `url_sources` variant under which a source contributes in
                          full: every result of the tool filter's source, or all user input.

                        - `BetaWebFetchURLSourceNone object`

                          The `url_sources` variant under which a source contributes nothing:
                          no result of the tool filter's source, or no user input.

                        - `BetaWebFetchURLSourceOnly object`

                          The tool filter variant under which only the named tools' results
                          contribute.

                        - `BetaWebFetchURLSourceExcept object`

                          The tool filter variant under which every result but the named
                          tools' contributes.

                      - `user_input: optional BetaWebFetchURLSourceAll or BetaWebFetchURLSourceNone`

                        Whether URLs in user messages are fetchable: "all" or "none".

                        - `BetaWebFetchURLSourceAll object`

                          The `url_sources` variant under which a source contributes in
                          full: every result of the tool filter's source, or all user input.

                        - `BetaWebFetchURLSourceNone object`

                          The `url_sources` variant under which a source contributes nothing:
                          no result of the tool filter's source, or no user input.

                  - `BetaWebSearchTool20260209 object`

                    - `type: "web_search_20260209"`

                    - `name: "web_search"`

                      Name of the tool.

                      This is how the tool will be called by the model and in `tool_use` blocks.

                    - `allowed_callers: optional array of "direct" or "code_execution_20250825" or "code_execution_20260120" or "code_execution_20260521"`

                      - `"direct"`

                      - `"code_execution_20250825"`

                      - `"code_execution_20260120"`

                      - `"code_execution_20260521"`

                    - `allowed_domains: optional array of string or null`

                      If provided, only these domains will be included in results. Cannot be used alongside `blocked_domains`.

                    - `blocked_domains: optional array of string or null`

                      If provided, these domains will never appear in results. Cannot be used alongside `allowed_domains`.

                    - `cache_control: optional BetaCacheControlEphemeral or null`

                      Create a cache control breakpoint at this content block.

                    - `defer_loading: optional boolean`

                      If true, tool will not be included in initial system prompt. Only loaded when returned via tool_reference from tool search.

                    - `max_uses: optional number or null`

                      Maximum number of times the tool can be used in the API request.

                      minimum: 1

                    - `strict: optional boolean`

                      When true, guarantees schema validation on tool names and inputs

                    - `user_location: optional BetaUserLocation or null`

                      Parameters for the user's location. Used to provide more relevant search results.

                  - `BetaWebFetchTool20260209 object`

                    - `type: "web_fetch_20260209"`

                    - `name: "web_fetch"`

                      Name of the tool.

                      This is how the tool will be called by the model and in `tool_use` blocks.

                    - `allowed_callers: optional array of "direct" or "code_execution_20250825" or "code_execution_20260120" or "code_execution_20260521"`

                      - `"direct"`

                      - `"code_execution_20250825"`

                      - `"code_execution_20260120"`

                      - `"code_execution_20260521"`

                    - `allowed_domains: optional array of string or null`

                      List of domains to allow fetching from

                    - `blocked_domains: optional array of string or null`

                      List of domains to block fetching from

                    - `cache_control: optional BetaCacheControlEphemeral or null`

                      Create a cache control breakpoint at this content block.

                    - `citations: optional BetaCitationsConfigParam or null`

                      Citations configuration for fetched documents. Citations are disabled by default.

                    - `defer_loading: optional boolean`

                      If true, tool will not be included in initial system prompt. Only loaded when returned via tool_reference from tool search.

                    - `max_content_tokens: optional number or null`

                      Maximum number of tokens used by including web page text content in the context. The limit is approximate and does not apply to binary content such as PDFs.

                      minimum: 1

                    - `max_uses: optional number or null`

                      Maximum number of times the tool can be used in the API request.

                      minimum: 1

                    - `strict: optional boolean`

                      When true, guarantees schema validation on tool names and inputs

                    - `url_sources: optional BetaWebFetchURLSources or null`

                      Which sources contribute to the set of URLs the tool may fetch. Omitted means every source.

                  - `BetaWebFetchTool20260309 object`

                    Web fetch tool with use_cache parameter for bypassing cached content.

                    - `type: "web_fetch_20260309"`

                    - `name: "web_fetch"`

                      Name of the tool.

                      This is how the tool will be called by the model and in `tool_use` blocks.

                    - `allowed_callers: optional array of "direct" or "code_execution_20250825" or "code_execution_20260120" or "code_execution_20260521"`

                      - `"direct"`

                      - `"code_execution_20250825"`

                      - `"code_execution_20260120"`

                      - `"code_execution_20260521"`

                    - `allowed_domains: optional array of string or null`

                      List of domains to allow fetching from

                    - `blocked_domains: optional array of string or null`

                      List of domains to block fetching from

                    - `cache_control: optional BetaCacheControlEphemeral or null`

                      Create a cache control breakpoint at this content block.

                    - `citations: optional BetaCitationsConfigParam or null`

                      Citations configuration for fetched documents. Citations are disabled by default.

                    - `defer_loading: optional boolean`

                      If true, tool will not be included in initial system prompt. Only loaded when returned via tool_reference from tool search.

                    - `max_content_tokens: optional number or null`

                      Maximum number of tokens used by including web page text content in the context. The limit is approximate and does not apply to binary content such as PDFs.

                      minimum: 1

                    - `max_uses: optional number or null`

                      Maximum number of times the tool can be used in the API request.

                      minimum: 1

                    - `strict: optional boolean`

                      When true, guarantees schema validation on tool names and inputs

                    - `url_sources: optional BetaWebFetchURLSources or null`

                      Which sources contribute to the set of URLs the tool may fetch. Omitted means every source.

                    - `use_cache: optional boolean`

                      Whether to use cached content. Set to false to bypass the cache and fetch fresh content. Only set to false when the user explicitly requests fresh content or when fetching rapidly-changing sources.

                  - `BetaWebSearchTool20260318 object`

                    - `type: "web_search_20260318"`

                    - `name: "web_search"`

                      Name of the tool.

                      This is how the tool will be called by the model and in `tool_use` blocks.

                    - `allowed_callers: optional array of "direct" or "code_execution_20250825" or "code_execution_20260120" or "code_execution_20260521"`

                      - `"direct"`

                      - `"code_execution_20250825"`

                      - `"code_execution_20260120"`

                      - `"code_execution_20260521"`

                    - `allowed_domains: optional array of string or null`

                      If provided, only these domains will be included in results. Cannot be used alongside `blocked_domains`.

                    - `blocked_domains: optional array of string or null`

                      If provided, these domains will never appear in results. Cannot be used alongside `allowed_domains`.

                    - `cache_control: optional BetaCacheControlEphemeral or null`

                      Create a cache control breakpoint at this content block.

                    - `defer_loading: optional boolean`

                      If true, tool will not be included in initial system prompt. Only loaded when returned via tool_reference from tool search.

                    - `max_uses: optional number or null`

                      Maximum number of times the tool can be used in the API request.

                      minimum: 1

                    - `response_inclusion: optional "full" or "excluded"`

                      How this tool's result blocks appear in the API response when the result was consumed by a completed code_execution call in the same turn. 'full' returns the complete content (default). 'excluded' drops the nested server_tool_use and result block pair entirely. Results from direct calls, or from code_execution calls that paused before completing, are always returned in full so they can be sent back on the next turn.

                      - `"full"`

                      - `"excluded"`

                    - `strict: optional boolean`

                      When true, guarantees schema validation on tool names and inputs

                    - `user_location: optional BetaUserLocation or null`

                      Parameters for the user's location. Used to provide more relevant search results.

                  - `BetaWebFetchTool20260318 object`

                    - `type: "web_fetch_20260318"`

                    - `name: "web_fetch"`

                      Name of the tool.

                      This is how the tool will be called by the model and in `tool_use` blocks.

                    - `allowed_callers: optional array of "direct" or "code_execution_20250825" or "code_execution_20260120" or "code_execution_20260521"`

                      - `"direct"`

                      - `"code_execution_20250825"`

                      - `"code_execution_20260120"`

                      - `"code_execution_20260521"`

                    - `allowed_domains: optional array of string or null`

                      List of domains to allow fetching from

                    - `blocked_domains: optional array of string or null`

                      List of domains to block fetching from

                    - `cache_control: optional BetaCacheControlEphemeral or null`

                      Create a cache control breakpoint at this content block.

                    - `citations: optional BetaCitationsConfigParam or null`

                      Citations configuration for fetched documents. Citations are disabled by default.

                    - `defer_loading: optional boolean`

                      If true, tool will not be included in initial system prompt. Only loaded when returned via tool_reference from tool search.

                    - `max_content_tokens: optional number or null`

                      Maximum number of tokens used by including web page text content in the context. The limit is approximate and does not apply to binary content such as PDFs.

                      minimum: 1

                    - `max_uses: optional number or null`

                      Maximum number of times the tool can be used in the API request.

                      minimum: 1

                    - `response_inclusion: optional "full" or "excluded"`

                      How this tool's result blocks appear in the API response when the result was consumed by a completed code_execution call in the same turn. 'full' returns the complete content (default). 'excluded' drops the nested server_tool_use and result block pair entirely. Results from direct calls, or from code_execution calls that paused before completing, are always returned in full so they can be sent back on the next turn.

                      - `"full"`

                      - `"excluded"`

                    - `strict: optional boolean`

                      When true, guarantees schema validation on tool names and inputs

                    - `url_sources: optional BetaWebFetchURLSources or null`

                      Which sources contribute to the set of URLs the tool may fetch. Omitted means every source.

                    - `use_cache: optional boolean`

                      Whether to use cached content. Set to false to bypass the cache and fetch fresh content. Only set to false when the user explicitly requests fresh content or when fetching rapidly-changing sources.

                  - `BetaAdvisorTool20260301 object`

                    - `type: "advisor_20260301"`

                    - `model: Model`

                      The model that will complete your prompt.

                      See [models](https://docs.anthropic.com/en/docs/models-overview) for additional details and options.

                      - `"claude-opus-5-6"`

                        Powerful intelligence for coding, knowledge work, and long-running agents

                      - `"claude-sonnet-5-6"`

                        Efficient model for coding and agents

                      - `"claude-fable-5-2"`

                        Built for the most ambitious work in coding, enterprise workflows, and the sciences

                      - `"claude-mythos-5-2"`

                        Built for the most demanding cybersecurity and life sciences research, available through verification programs

                      - `"claude-haiku-5-5"`

                        Fastest model for high-volume, real-time tasks

                      - `"claude-sonnet-5-5"`

                        Efficient model for coding and agents

                      - `"claude-fable-5-1"`

                        Frontier intelligence for ambitious tasks across coding, scientific discovery, and enterprise workflows

                      - `"claude-opus-5-5"`

                        Powerful intelligence for coding, knowledge work, and long-running agents

                      - `"claude-mythos-5-1"`

                        Our most capable model for cybersecurity and biology research, available through trusted access programs

                      - `"claude-sonnet-5"`

                        Efficient model for coding and agents

                      - `"claude-fable-5"`

                        Next generation of intelligence for the hardest knowledge work and coding problems

                      - `"claude-mythos-5"`

                        Most capable model for cybersecurity and biology research

                      - `"claude-opus-5"`

                        Powerful intelligence for long-running agents and coding

                      - `"claude-opus-4-8"`

                        Powerful intelligence for long-running agents and coding

                      - `"claude-opus-4-7"`

                        Powerful intelligence for long-running agents and coding

                      - `"claude-opus-4-6"`

                        Powerful intelligence for long-running agents and coding

                      - `"claude-sonnet-4-6"`

                        Best combination of speed and intelligence

                      - `"claude-haiku-4-5"`

                      - `"claude-haiku-4-5-20251001"`

                      - `"claude-opus-4-5"`

                        **Deprecated**: Will reach end-of-life on January 22, 2027. Please migrate to claude-opus-5-5. Visit https://docs.anthropic.com/en/docs/resources/model-deprecations for more information.

                        Powerful intelligence for long-running agents and coding

                      - `"claude-opus-4-5-20251101"`

                        **Deprecated**: Will reach end-of-life on January 22, 2027. Please migrate to claude-opus-5-5. Visit https://docs.anthropic.com/en/docs/resources/model-deprecations for more information.

                        Powerful intelligence for long-running agents and coding

                      - `string`

                    - `name: "advisor"`

                      Name of the tool.

                      This is how the tool will be called by the model and in `tool_use` blocks.

                    - `allowed_callers: optional array of "direct" or "code_execution_20250825" or "code_execution_20260120" or "code_execution_20260521"`

                      - `"direct"`

                      - `"code_execution_20250825"`

                      - `"code_execution_20260120"`

                      - `"code_execution_20260521"`

                    - `cache_control: optional BetaCacheControlEphemeral or null`

                      Create a cache control breakpoint at this content block.

                    - `caching: optional BetaCacheControlEphemeral or null`

                      Caching for the advisor's own prompt. When set, each advisor call writes a cache entry at the given TTL so subsequent calls in the same conversation read the stable prefix. When omitted, the advisor prompt is not cached.

                    - `defer_loading: optional boolean`

                      If true, tool will not be included in initial system prompt. Only loaded when returned via tool_reference from tool search.

                    - `max_tokens: optional number or null`

                      Bounds the advisor's total output (thinking + text) per call. When the advisor hits this cap, the returned advisor_result or advisor_redacted_result block carries stop_reason='max_tokens', and a truncation note is appended to the advice text the worker model sees (inside the encrypted blob in redacted mode). When set, the API also passes the advisor its remaining-token budget, so the advisor shapes its output toward the cap. When omitted, the advisor model's default output cap applies and the API doesn't pass a budget.

                      minimum: 1024

                    - `max_uses: optional number or null`

                      Maximum number of times the tool can be used in the API request.

                      minimum: 1

                    - `strict: optional boolean`

                      When true, guarantees schema validation on tool names and inputs

                  - `BetaToolSearchToolBM25_20251119 object`

                    - `type: "tool_search_tool_bm25_20251119" or "tool_search_tool_bm25"`

                      - `"tool_search_tool_bm25_20251119"`

                      - `"tool_search_tool_bm25"`

                    - `name: "tool_search_tool_bm25"`

                      Name of the tool.

                      This is how the tool will be called by the model and in `tool_use` blocks.

                    - `allowed_callers: optional array of "direct" or "code_execution_20250825" or "code_execution_20260120" or "code_execution_20260521"`

                      - `"direct"`

                      - `"code_execution_20250825"`

                      - `"code_execution_20260120"`

                      - `"code_execution_20260521"`

                    - `cache_control: optional BetaCacheControlEphemeral or null`

                      Create a cache control breakpoint at this content block.

                    - `defer_loading: optional boolean`

                      If true, tool will not be included in initial system prompt. Only loaded when returned via tool_reference from tool search.

                    - `strict: optional boolean`

                      When true, guarantees schema validation on tool names and inputs

                  - `BetaToolSearchToolRegex20251119 object`

                    - `type: "tool_search_tool_regex_20251119" or "tool_search_tool_regex"`

                      - `"tool_search_tool_regex_20251119"`

                      - `"tool_search_tool_regex"`

                    - `name: "tool_search_tool_regex"`

                      Name of the tool.

                      This is how the tool will be called by the model and in `tool_use` blocks.

                    - `allowed_callers: optional array of "direct" or "code_execution_20250825" or "code_execution_20260120" or "code_execution_20260521"`

                      - `"direct"`

                      - `"code_execution_20250825"`

                      - `"code_execution_20260120"`

                      - `"code_execution_20260521"`

                    - `cache_control: optional BetaCacheControlEphemeral or null`

                      Create a cache control breakpoint at this content block.

                    - `defer_loading: optional boolean`

                      If true, tool will not be included in initial system prompt. Only loaded when returned via tool_reference from tool search.

                    - `strict: optional boolean`

                      When true, guarantees schema validation on tool names and inputs

                  - `BetaMCPToolset object`

                    Configuration for a group of tools from an MCP server.

                    Allows configuring enabled status and defer_loading for all tools
                    from an MCP server, with optional per-tool overrides.

                    - `type: "mcp_toolset"`

                    - `mcp_server_name: string`

                      Name of the MCP server to configure tools for

                      minLength: 1, maxLength: 255

                    - `cache_control: optional BetaCacheControlEphemeral or null`

                      Create a cache control breakpoint at this content block.

                    - `configs: optional map[BetaMCPToolConfig] or null`

                      Configuration overrides for specific tools, keyed by tool name

                      - `defer_loading: optional boolean`

                      - `enabled: optional boolean`

                    - `default_config: optional BetaMCPToolDefaultConfig`

                      Default configuration applied to all tools from this server

                      - `defer_loading: optional boolean`

                      - `enabled: optional boolean`

                    - `tools: optional array of BetaMCPToolParam or null`

                      The server's tool listing, pinned: when present, the server is not asked for its tools before sampling and exactly these entries, with `default_config` and `configs` applied, are the toolset's tools. Copy it from the `mcp_tool_listing` block of an earlier response.

                      - `input_schema: map[unknown]`

                        The tool's input schema as the MCP server lists it, verbatim.

                      - `name: string`

                        The tool's name as the MCP server lists it (not prefixed with the server name).

                        minLength: 1

                      - `description: optional string or null`

                        The tool's description as the MCP server lists it.

                  - `BetaWaitTool20261101 object`

                    The tool that the model calls when it has nothing to do until a running
                    tool call has a result.

                    Declare it from the first request of a conversation, so that `tools` does not
                    change midway. A request must declare it once `messages` holds a `tool_result`
                    whose `status` is `running`, or a later result for the same call.

                    The API does not wait. After a `wait` call, send your next request when a
                    result is ready, or when any `timeout_seconds` in the `wait` call's input or
                    your `max_wait_seconds` has passed. In that request, answer the `wait` call
                    with a `tool_result` of its own, and send each ready result as a `tool_result`
                    with the `tool_use_id` of the call that it belongs to.

                    - `type: "wait_20261101"`

                    - `name: "wait"`

                      Name of the tool.

                      This is how the tool will be called by the model and in `tool_use` blocks.

                    - `cache_control: optional BetaCacheControlEphemeral or null`

                      Create a cache control breakpoint at this content block.

                    - `max_wait_seconds: optional number`

                      The longest that one wait may last, in seconds. The model is told this limit. The API does not enforce it, so your code must end the wait.

                      minimum: 1, maximum: 86400

            - `cache_control: optional BetaCacheControlEphemeral or null`

              Create a cache control breakpoint at this content block.

          - `BetaRequestToolRemovalBlock object`

            Mid-conversation directive to withdraw a tool.

            `tool` references a tool (or MCP toolset) by name: one declared in the
            request's `tools` or defined earlier in `messages`. It is no longer
            offered to the model from this point in the conversation onward.

            - `type: "tool_removal"`

            - `tool: BetaToolChangeToolReference or BetaToolChangeMCPToolReference or BetaToolChangeMCPToolsetReference`

              - `BetaToolChangeToolReference object`

                Reference to a single tool, by the name the model uses to call it: a
                tool declared in `tools` or defined by an earlier `tool_addition`
                block. Does not accept the composed `{server}_{name}` form the server
                assigns to MCP-resolved tools; use `mcp_tool_reference` or
                `mcp_toolset_reference` for those.

              - `BetaToolChangeMCPToolReference object`

                Reference to a single MCP tool by its server and remote name; the
                same `server_name`/`name` pair `mcp_tool_use` carries.

              - `BetaToolChangeMCPToolsetReference object`

                Reference to every tool in the named MCP server's toolset.

            - `cache_control: optional BetaCacheControlEphemeral or null`

              Create a cache control breakpoint at this content block.

      - `BetaRequestToolAdditionBlock object`

        Mid-conversation directive to make a tool available.

        `tool` is a reference to a tool (or MCP toolset) declared in the
        request's `tools`. Under the `inline-tools-2026-09-15` beta it may
        instead be a reference to a tool defined earlier in `messages`, or a
        `tool_definition` object that carries an inline tool definition in
        `definition` (the same object a `tools` entry holds). An `mcp_toolset`
        definition also requires `mcp-client-2026-09-15` or a later MCP beta. The tool is
        offered to the model from this point in the conversation onward.

      - `BetaRequestToolRemovalBlock object`

        Mid-conversation directive to withdraw a tool.

        `tool` references a tool (or MCP toolset) by name: one declared in the
        request's `tools` or defined earlier in `messages`. It is no longer
        offered to the model from this point in the conversation onward.

      - `BetaMCPToolListingBlockParam object`

        The tool listing an MCP server returned while an earlier response was
        produced, as that response carried it. Send the assistant message back
        unchanged, this block included, and the server uses this listing for the
        matching `mcp_toolset` instead of asking the MCP server again.

        - `type: "mcp_tool_listing"`

        - `mcp_server_name: string`

          The name of the MCP server this listing came from, as `mcp_servers` declares it.

          minLength: 1, maxLength: 255

        - `tools: array of BetaMCPToolParam`

          The server's tools, exactly as the response listed them.

          - `input_schema: map[unknown]`

            The tool's input schema as the MCP server lists it, verbatim.

          - `name: string`

            The tool's name as the MCP server lists it (not prefixed with the server name).

            minLength: 1

          - `description: optional string or null`

            The tool's description as the MCP server lists it.

      - `BetaFallbackBlockParam object`

        A `fallback` block echoed back from a prior response.

        Accepted in `messages[].content` and not rendered into the prompt; not
        validated against the request's `fallbacks` chain or top-level `model`.

        When you send the assistant turn back, keep this block in its
        original position. The block marks the boundary between content produced
        before and after a fallback hop, and the server relies on that boundary
        to validate the turn: when thinking runs flank the boundary, omitting
        the block merges them into one span the server cannot validate (the
        request is rejected), and moving it into the middle of a single run is
        likewise rejected; between non-thinking blocks the block's placement has
        no effect on thinking validation.

        Some blocks from before the turn's final `fallback` block must be left
        out when you send the turn back, and no `tool_result` is sent for a
        `tool_use` block you left out.

        See the [refusals and fallback guide](https://platform.claude.com/docs/en/build-with-claude/refusals-and-fallback?sdk=http#continuing-the-conversation) to learn which blocks to keep.

        - `type: "fallback"`

        - `from: BetaFallbackInfoParam`

          Identifies one hop of a fallback transition.

          - `model: Model`

            The model that will complete your prompt.

            See [models](https://docs.anthropic.com/en/docs/models-overview) for additional details and options.

        - `to: BetaFallbackInfoParam`

          Identifies one hop of a fallback transition.

        - `trigger: optional unknown`

          The response block's `trigger`, echoed verbatim. Accepted and ignored by the server; any object or `null` is allowed.

  - `role: "user"`

### Beta Wait Tool 20261101

- `BetaWaitTool20261101 object`

  The tool that the model calls when it has nothing to do until a running
  tool call has a result.

  Declare it from the first request of a conversation, so that `tools` does not
  change midway. A request must declare it once `messages` holds a `tool_result`
  whose `status` is `running`, or a later result for the same call.

  The API does not wait. After a `wait` call, send your next request when a
  result is ready, or when any `timeout_seconds` in the `wait` call's input or
  your `max_wait_seconds` has passed. In that request, answer the `wait` call
  with a `tool_result` of its own, and send each ready result as a `tool_result`
  with the `tool_use_id` of the call that it belongs to.

  - `type: "wait_20261101"`

  - `name: "wait"`

    Name of the tool.

    This is how the tool will be called by the model and in `tool_use` blocks.

  - `cache_control: optional BetaCacheControlEphemeral or null`

    Create a cache control breakpoint at this content block.

    - `type: "ephemeral"`

    - `ttl: optional "5m" or "1h"`

      The time-to-live for the cache control breakpoint.

      This may be one the following values:

      - `5m`: 5 minutes
      - `1h`: 1 hour

      Defaults to `5m`. See [prompt caching pricing](https://platform.claude.com/docs/en/build-with-claude/prompt-caching?sdk=http) for details.

      - `"5m"`

      - `"1h"`

  - `max_wait_seconds: optional number`

    The longest that one wait may last, in seconds. The model is told this limit. The API does not enforce it, so your code must end the wait.

    minimum: 1, maximum: 86400

### Beta Web Fetch Block

- `BetaWebFetchBlock object`

  - `type: "web_fetch_result"`

    default: web_fetch_result

  - `content: BetaDocumentBlock`

    - `type: "document"`

      default: document

    - `citations: BetaCitationConfig or null`

      Citation configuration for the document

      - `enabled: boolean`

        default: false

    - `source: BetaBase64PDFSource or BetaPlainTextSource`

      - `BetaBase64PDFSource object`

        - `type: "base64"`

        - `data: string`

          format: byte

        - `media_type: "application/pdf"`

      - `BetaPlainTextSource object`

        - `type: "text"`

        - `data: string`

        - `media_type: "text/plain"`

    - `title: string or null`

      The title of the document

  - `retrieved_at: string or null`

    ISO 8601 timestamp when the content was retrieved

  - `url: string`

    Fetched content URL

### Beta Web Fetch Block Param

- `BetaWebFetchBlockParam object`

  - `type: "web_fetch_result"`

  - `content: BetaRequestDocumentBlock`

    - `type: "document"`

    - `source: BetaBase64PDFSource or BetaPlainTextSource or BetaContentBlockSource or 2 more`

      - `BetaBase64PDFSource object`

        - `type: "base64"`

        - `data: string`

          format: byte

        - `media_type: "application/pdf"`

      - `BetaPlainTextSource object`

        - `type: "text"`

        - `data: string`

        - `media_type: "text/plain"`

      - `BetaContentBlockSource object`

        - `type: "content"`

        - `content: string or array of BetaContentBlockSourceContent`

          - `string`

          - `BetaContentBlockSourceContent = array of BetaContentBlockSourceContent`

            - `BetaTextBlockParam object`

              - `type: "text"`

              - `text: string`

                minLength: 1

              - `cache_control: optional BetaCacheControlEphemeral or null`

                Create a cache control breakpoint at this content block.

                - `type: "ephemeral"`

                - `ttl: optional "5m" or "1h"`

                  The time-to-live for the cache control breakpoint.

                  This may be one the following values:

                  - `5m`: 5 minutes
                  - `1h`: 1 hour

                  Defaults to `5m`. See [prompt caching pricing](https://platform.claude.com/docs/en/build-with-claude/prompt-caching?sdk=http) for details.

                  - `"5m"`

                  - `"1h"`

              - `citations: optional array of BetaTextCitationParam or null`

                - `BetaCitationCharLocationParam object`

                  - `type: "char_location"`

                  - `cited_text: string`

                  - `document_index: number`

                    minimum: 0

                  - `document_title: string or null`

                    minLength: 1, maxLength: 500

                  - `end_char_index: number`

                  - `start_char_index: number`

                    minimum: 0

                - `BetaCitationPageLocationParam object`

                  - `type: "page_location"`

                  - `cited_text: string`

                  - `document_index: number`

                    minimum: 0

                  - `document_title: string or null`

                    minLength: 1, maxLength: 500

                  - `end_page_number: number`

                  - `start_page_number: number`

                    minimum: 1

                - `BetaCitationContentBlockLocationParam object`

                  - `type: "content_block_location"`

                  - `cited_text: string`

                    The full text of the cited block range, concatenated.

                    Always equals the contents of `content[start_block_index:end_block_index]` joined together. The text block is the minimal citable unit; this field is never a substring of a single block. Not counted toward output tokens, and not counted toward input tokens when sent back in subsequent turns.

                  - `document_index: number`

                    minimum: 0

                  - `document_title: string or null`

                    minLength: 1, maxLength: 500

                  - `end_block_index: number`

                    Exclusive 0-based end index of the cited block range in the source's `content` array.

                    Always greater than `start_block_index`; a single-block citation has `end_block_index = start_block_index + 1`.

                  - `start_block_index: number`

                    0-based index of the first cited block in the source's `content` array.

                    minimum: 0

                - `BetaCitationWebSearchResultLocationParam object`

                  - `type: "web_search_result_location"`

                  - `cited_text: string`

                  - `encrypted_index: string`

                  - `title: string or null`

                    minLength: 1, maxLength: 512

                  - `url: string`

                    minLength: 1

                - `BetaCitationSearchResultLocationParam object`

                  - `type: "search_result_location"`

                  - `cited_text: string`

                    The full text of the cited block range, concatenated.

                    Always equals the contents of `content[start_block_index:end_block_index]` joined together. The text block is the minimal citable unit; this field is never a substring of a single block. Not counted toward output tokens, and not counted toward input tokens when sent back in subsequent turns.

                  - `end_block_index: number`

                    Exclusive 0-based end index of the cited block range in the source's `content` array.

                    Always greater than `start_block_index`; a single-block citation has `end_block_index = start_block_index + 1`.

                  - `search_result_index: number`

                    0-based index of the cited search result among all `search_result` content blocks in the request, in the order they appear across messages and tool results.

                    Counted separately from `document_index`; server-side web search results are not included in this count.

                    minimum: 0

                  - `source: string`

                  - `start_block_index: number`

                    0-based index of the first cited block in the source's `content` array.

                    minimum: 0

                  - `title: string or null`

            - `BetaImageBlockParam object`

              - `type: "image"`

              - `source: BetaBase64ImageSource or BetaURLImageSource or BetaFileImageSource`

                - `BetaBase64ImageSource object`

                  - `type: "base64"`

                  - `data: string`

                    format: byte

                  - `media_type: "image/jpeg" or "image/png" or "image/gif" or "image/webp"`

                    - `"image/jpeg"`

                    - `"image/png"`

                    - `"image/gif"`

                    - `"image/webp"`

                - `BetaURLImageSource object`

                  - `type: "url"`

                  - `url: string`

                - `BetaFileImageSource object`

                  - `type: "file"`

                  - `file_id: string`

              - `cache_control: optional BetaCacheControlEphemeral or null`

                Create a cache control breakpoint at this content block.

              - `transformations: optional BetaImageTransformationsParam or null`

                Configures the transformations the server applies to this image before the model observes it. Each key names a condition the server transforms images for; its value selects the transformation applied. Omitted keys keep their default behavior, and an empty object is equivalent to omitting the field.

                - `oversized_image: optional "downsize" or "error"`

                  What the server does when this image exceeds the model's maximum image size. `"downsize"` (the default) scales the image down to fit, which changes the dimensions the model observes without telling you. `"error"` instead rejects the request with a 400 error naming the image's dimensions and the largest dimensions that fit, so you can scale the image deliberately — your image is never silently scaled down.

                  - `"downsize"`

                  - `"error"`

      - `BetaURLPDFSource object`

        - `type: "url"`

        - `url: string`

      - `BetaFileDocumentSource object`

        - `type: "file"`

        - `file_id: string`

    - `cache_control: optional BetaCacheControlEphemeral or null`

      Create a cache control breakpoint at this content block.

    - `citations: optional BetaCitationsConfigParam or null`

      - `enabled: optional boolean`

    - `context: optional string or null`

      minLength: 1

    - `title: optional string or null`

      minLength: 1, maxLength: 500

  - `url: string`

    Fetched content URL

  - `retrieved_at: optional string or null`

    ISO 8601 timestamp when the content was retrieved

### Beta Web Fetch Tool 20250910

- `BetaWebFetchTool20250910 object`

  - `type: "web_fetch_20250910"`

  - `name: "web_fetch"`

    Name of the tool.

    This is how the tool will be called by the model and in `tool_use` blocks.

  - `allowed_callers: optional array of "direct" or "code_execution_20250825" or "code_execution_20260120" or "code_execution_20260521"`

    - `"direct"`

    - `"code_execution_20250825"`

    - `"code_execution_20260120"`

    - `"code_execution_20260521"`

  - `allowed_domains: optional array of string or null`

    List of domains to allow fetching from

  - `blocked_domains: optional array of string or null`

    List of domains to block fetching from

  - `cache_control: optional BetaCacheControlEphemeral or null`

    Create a cache control breakpoint at this content block.

    - `type: "ephemeral"`

    - `ttl: optional "5m" or "1h"`

      The time-to-live for the cache control breakpoint.

      This may be one the following values:

      - `5m`: 5 minutes
      - `1h`: 1 hour

      Defaults to `5m`. See [prompt caching pricing](https://platform.claude.com/docs/en/build-with-claude/prompt-caching?sdk=http) for details.

      - `"5m"`

      - `"1h"`

  - `citations: optional BetaCitationsConfigParam or null`

    Citations configuration for fetched documents. Citations are disabled by default.

    - `enabled: optional boolean`

  - `defer_loading: optional boolean`

    If true, tool will not be included in initial system prompt. Only loaded when returned via tool_reference from tool search.

  - `max_content_tokens: optional number or null`

    Maximum number of tokens used by including web page text content in the context. The limit is approximate and does not apply to binary content such as PDFs.

    minimum: 1

  - `max_uses: optional number or null`

    Maximum number of times the tool can be used in the API request.

    minimum: 1

  - `strict: optional boolean`

    When true, guarantees schema validation on tool names and inputs

  - `url_sources: optional BetaWebFetchURLSources or null`

    Which sources contribute to the set of URLs the tool may fetch. Omitted means every source.

    - `client_tool_results: optional BetaWebFetchURLSourceAll or BetaWebFetchURLSourceNone or BetaWebFetchURLSourceOnly or BetaWebFetchURLSourceExcept`

      Which client tools' results contribute fetchable URLs: "all", "none", or an only or except list of client tool names from tools[].

      - `BetaWebFetchURLSourceAll object`

        The `url_sources` variant under which a source contributes in
        full: every result of the tool filter's source, or all user input.

        - `type: "all"`

      - `BetaWebFetchURLSourceNone object`

        The `url_sources` variant under which a source contributes nothing:
        no result of the tool filter's source, or no user input.

        - `type: "none"`

      - `BetaWebFetchURLSourceOnly object`

        The tool filter variant under which only the named tools' results
        contribute.

        - `type: "only"`

        - `tools: array of BetaWebFetchURLSourceToolReference`

          - `type: "tool_reference"`

          - `name: string`

      - `BetaWebFetchURLSourceExcept object`

        The tool filter variant under which every result but the named
        tools' contributes.

        - `type: "except"`

        - `tools: array of BetaWebFetchURLSourceToolReference`

          - `type: "tool_reference"`

          - `name: string`

    - `server_tool_results: optional BetaWebFetchURLSourceAll or BetaWebFetchURLSourceNone or BetaWebFetchURLSourceOnly or BetaWebFetchURLSourceExcept`

      Which server tools' results contribute fetchable URLs: "all", "none", or an only or except list of server tool names from tools[]; only web_search and web_fetch results ever contribute.

      - `BetaWebFetchURLSourceAll object`

        The `url_sources` variant under which a source contributes in
        full: every result of the tool filter's source, or all user input.

      - `BetaWebFetchURLSourceNone object`

        The `url_sources` variant under which a source contributes nothing:
        no result of the tool filter's source, or no user input.

      - `BetaWebFetchURLSourceOnly object`

        The tool filter variant under which only the named tools' results
        contribute.

      - `BetaWebFetchURLSourceExcept object`

        The tool filter variant under which every result but the named
        tools' contributes.

    - `user_input: optional BetaWebFetchURLSourceAll or BetaWebFetchURLSourceNone`

      Whether URLs in user messages are fetchable: "all" or "none".

      - `BetaWebFetchURLSourceAll object`

        The `url_sources` variant under which a source contributes in
        full: every result of the tool filter's source, or all user input.

      - `BetaWebFetchURLSourceNone object`

        The `url_sources` variant under which a source contributes nothing:
        no result of the tool filter's source, or no user input.

### Beta Web Fetch Tool 20260209

- `BetaWebFetchTool20260209 object`

  - `type: "web_fetch_20260209"`

  - `name: "web_fetch"`

    Name of the tool.

    This is how the tool will be called by the model and in `tool_use` blocks.

  - `allowed_callers: optional array of "direct" or "code_execution_20250825" or "code_execution_20260120" or "code_execution_20260521"`

    - `"direct"`

    - `"code_execution_20250825"`

    - `"code_execution_20260120"`

    - `"code_execution_20260521"`

  - `allowed_domains: optional array of string or null`

    List of domains to allow fetching from

  - `blocked_domains: optional array of string or null`

    List of domains to block fetching from

  - `cache_control: optional BetaCacheControlEphemeral or null`

    Create a cache control breakpoint at this content block.

    - `type: "ephemeral"`

    - `ttl: optional "5m" or "1h"`

      The time-to-live for the cache control breakpoint.

      This may be one the following values:

      - `5m`: 5 minutes
      - `1h`: 1 hour

      Defaults to `5m`. See [prompt caching pricing](https://platform.claude.com/docs/en/build-with-claude/prompt-caching?sdk=http) for details.

      - `"5m"`

      - `"1h"`

  - `citations: optional BetaCitationsConfigParam or null`

    Citations configuration for fetched documents. Citations are disabled by default.

    - `enabled: optional boolean`

  - `defer_loading: optional boolean`

    If true, tool will not be included in initial system prompt. Only loaded when returned via tool_reference from tool search.

  - `max_content_tokens: optional number or null`

    Maximum number of tokens used by including web page text content in the context. The limit is approximate and does not apply to binary content such as PDFs.

    minimum: 1

  - `max_uses: optional number or null`

    Maximum number of times the tool can be used in the API request.

    minimum: 1

  - `strict: optional boolean`

    When true, guarantees schema validation on tool names and inputs

  - `url_sources: optional BetaWebFetchURLSources or null`

    Which sources contribute to the set of URLs the tool may fetch. Omitted means every source.

    - `client_tool_results: optional BetaWebFetchURLSourceAll or BetaWebFetchURLSourceNone or BetaWebFetchURLSourceOnly or BetaWebFetchURLSourceExcept`

      Which client tools' results contribute fetchable URLs: "all", "none", or an only or except list of client tool names from tools[].

      - `BetaWebFetchURLSourceAll object`

        The `url_sources` variant under which a source contributes in
        full: every result of the tool filter's source, or all user input.

        - `type: "all"`

      - `BetaWebFetchURLSourceNone object`

        The `url_sources` variant under which a source contributes nothing:
        no result of the tool filter's source, or no user input.

        - `type: "none"`

      - `BetaWebFetchURLSourceOnly object`

        The tool filter variant under which only the named tools' results
        contribute.

        - `type: "only"`

        - `tools: array of BetaWebFetchURLSourceToolReference`

          - `type: "tool_reference"`

          - `name: string`

      - `BetaWebFetchURLSourceExcept object`

        The tool filter variant under which every result but the named
        tools' contributes.

        - `type: "except"`

        - `tools: array of BetaWebFetchURLSourceToolReference`

          - `type: "tool_reference"`

          - `name: string`

    - `server_tool_results: optional BetaWebFetchURLSourceAll or BetaWebFetchURLSourceNone or BetaWebFetchURLSourceOnly or BetaWebFetchURLSourceExcept`

      Which server tools' results contribute fetchable URLs: "all", "none", or an only or except list of server tool names from tools[]; only web_search and web_fetch results ever contribute.

      - `BetaWebFetchURLSourceAll object`

        The `url_sources` variant under which a source contributes in
        full: every result of the tool filter's source, or all user input.

      - `BetaWebFetchURLSourceNone object`

        The `url_sources` variant under which a source contributes nothing:
        no result of the tool filter's source, or no user input.

      - `BetaWebFetchURLSourceOnly object`

        The tool filter variant under which only the named tools' results
        contribute.

      - `BetaWebFetchURLSourceExcept object`

        The tool filter variant under which every result but the named
        tools' contributes.

    - `user_input: optional BetaWebFetchURLSourceAll or BetaWebFetchURLSourceNone`

      Whether URLs in user messages are fetchable: "all" or "none".

      - `BetaWebFetchURLSourceAll object`

        The `url_sources` variant under which a source contributes in
        full: every result of the tool filter's source, or all user input.

      - `BetaWebFetchURLSourceNone object`

        The `url_sources` variant under which a source contributes nothing:
        no result of the tool filter's source, or no user input.

### Beta Web Fetch Tool 20260309

- `BetaWebFetchTool20260309 object`

  Web fetch tool with use_cache parameter for bypassing cached content.

  - `type: "web_fetch_20260309"`

  - `name: "web_fetch"`

    Name of the tool.

    This is how the tool will be called by the model and in `tool_use` blocks.

  - `allowed_callers: optional array of "direct" or "code_execution_20250825" or "code_execution_20260120" or "code_execution_20260521"`

    - `"direct"`

    - `"code_execution_20250825"`

    - `"code_execution_20260120"`

    - `"code_execution_20260521"`

  - `allowed_domains: optional array of string or null`

    List of domains to allow fetching from

  - `blocked_domains: optional array of string or null`

    List of domains to block fetching from

  - `cache_control: optional BetaCacheControlEphemeral or null`

    Create a cache control breakpoint at this content block.

    - `type: "ephemeral"`

    - `ttl: optional "5m" or "1h"`

      The time-to-live for the cache control breakpoint.

      This may be one the following values:

      - `5m`: 5 minutes
      - `1h`: 1 hour

      Defaults to `5m`. See [prompt caching pricing](https://platform.claude.com/docs/en/build-with-claude/prompt-caching?sdk=http) for details.

      - `"5m"`

      - `"1h"`

  - `citations: optional BetaCitationsConfigParam or null`

    Citations configuration for fetched documents. Citations are disabled by default.

    - `enabled: optional boolean`

  - `defer_loading: optional boolean`

    If true, tool will not be included in initial system prompt. Only loaded when returned via tool_reference from tool search.

  - `max_content_tokens: optional number or null`

    Maximum number of tokens used by including web page text content in the context. The limit is approximate and does not apply to binary content such as PDFs.

    minimum: 1

  - `max_uses: optional number or null`

    Maximum number of times the tool can be used in the API request.

    minimum: 1

  - `strict: optional boolean`

    When true, guarantees schema validation on tool names and inputs

  - `url_sources: optional BetaWebFetchURLSources or null`

    Which sources contribute to the set of URLs the tool may fetch. Omitted means every source.

    - `client_tool_results: optional BetaWebFetchURLSourceAll or BetaWebFetchURLSourceNone or BetaWebFetchURLSourceOnly or BetaWebFetchURLSourceExcept`

      Which client tools' results contribute fetchable URLs: "all", "none", or an only or except list of client tool names from tools[].

      - `BetaWebFetchURLSourceAll object`

        The `url_sources` variant under which a source contributes in
        full: every result of the tool filter's source, or all user input.

        - `type: "all"`

      - `BetaWebFetchURLSourceNone object`

        The `url_sources` variant under which a source contributes nothing:
        no result of the tool filter's source, or no user input.

        - `type: "none"`

      - `BetaWebFetchURLSourceOnly object`

        The tool filter variant under which only the named tools' results
        contribute.

        - `type: "only"`

        - `tools: array of BetaWebFetchURLSourceToolReference`

          - `type: "tool_reference"`

          - `name: string`

      - `BetaWebFetchURLSourceExcept object`

        The tool filter variant under which every result but the named
        tools' contributes.

        - `type: "except"`

        - `tools: array of BetaWebFetchURLSourceToolReference`

          - `type: "tool_reference"`

          - `name: string`

    - `server_tool_results: optional BetaWebFetchURLSourceAll or BetaWebFetchURLSourceNone or BetaWebFetchURLSourceOnly or BetaWebFetchURLSourceExcept`

      Which server tools' results contribute fetchable URLs: "all", "none", or an only or except list of server tool names from tools[]; only web_search and web_fetch results ever contribute.

      - `BetaWebFetchURLSourceAll object`

        The `url_sources` variant under which a source contributes in
        full: every result of the tool filter's source, or all user input.

      - `BetaWebFetchURLSourceNone object`

        The `url_sources` variant under which a source contributes nothing:
        no result of the tool filter's source, or no user input.

      - `BetaWebFetchURLSourceOnly object`

        The tool filter variant under which only the named tools' results
        contribute.

      - `BetaWebFetchURLSourceExcept object`

        The tool filter variant under which every result but the named
        tools' contributes.

    - `user_input: optional BetaWebFetchURLSourceAll or BetaWebFetchURLSourceNone`

      Whether URLs in user messages are fetchable: "all" or "none".

      - `BetaWebFetchURLSourceAll object`

        The `url_sources` variant under which a source contributes in
        full: every result of the tool filter's source, or all user input.

      - `BetaWebFetchURLSourceNone object`

        The `url_sources` variant under which a source contributes nothing:
        no result of the tool filter's source, or no user input.

  - `use_cache: optional boolean`

    Whether to use cached content. Set to false to bypass the cache and fetch fresh content. Only set to false when the user explicitly requests fresh content or when fetching rapidly-changing sources.

### Beta Web Fetch Tool 20260318

- `BetaWebFetchTool20260318 object`

  - `type: "web_fetch_20260318"`

  - `name: "web_fetch"`

    Name of the tool.

    This is how the tool will be called by the model and in `tool_use` blocks.

  - `allowed_callers: optional array of "direct" or "code_execution_20250825" or "code_execution_20260120" or "code_execution_20260521"`

    - `"direct"`

    - `"code_execution_20250825"`

    - `"code_execution_20260120"`

    - `"code_execution_20260521"`

  - `allowed_domains: optional array of string or null`

    List of domains to allow fetching from

  - `blocked_domains: optional array of string or null`

    List of domains to block fetching from

  - `cache_control: optional BetaCacheControlEphemeral or null`

    Create a cache control breakpoint at this content block.

    - `type: "ephemeral"`

    - `ttl: optional "5m" or "1h"`

      The time-to-live for the cache control breakpoint.

      This may be one the following values:

      - `5m`: 5 minutes
      - `1h`: 1 hour

      Defaults to `5m`. See [prompt caching pricing](https://platform.claude.com/docs/en/build-with-claude/prompt-caching?sdk=http) for details.

      - `"5m"`

      - `"1h"`

  - `citations: optional BetaCitationsConfigParam or null`

    Citations configuration for fetched documents. Citations are disabled by default.

    - `enabled: optional boolean`

  - `defer_loading: optional boolean`

    If true, tool will not be included in initial system prompt. Only loaded when returned via tool_reference from tool search.

  - `max_content_tokens: optional number or null`

    Maximum number of tokens used by including web page text content in the context. The limit is approximate and does not apply to binary content such as PDFs.

    minimum: 1

  - `max_uses: optional number or null`

    Maximum number of times the tool can be used in the API request.

    minimum: 1

  - `response_inclusion: optional "full" or "excluded"`

    How this tool's result blocks appear in the API response when the result was consumed by a completed code_execution call in the same turn. 'full' returns the complete content (default). 'excluded' drops the nested server_tool_use and result block pair entirely. Results from direct calls, or from code_execution calls that paused before completing, are always returned in full so they can be sent back on the next turn.

    - `"full"`

    - `"excluded"`

  - `strict: optional boolean`

    When true, guarantees schema validation on tool names and inputs

  - `url_sources: optional BetaWebFetchURLSources or null`

    Which sources contribute to the set of URLs the tool may fetch. Omitted means every source.

    - `client_tool_results: optional BetaWebFetchURLSourceAll or BetaWebFetchURLSourceNone or BetaWebFetchURLSourceOnly or BetaWebFetchURLSourceExcept`

      Which client tools' results contribute fetchable URLs: "all", "none", or an only or except list of client tool names from tools[].

      - `BetaWebFetchURLSourceAll object`

        The `url_sources` variant under which a source contributes in
        full: every result of the tool filter's source, or all user input.

        - `type: "all"`

      - `BetaWebFetchURLSourceNone object`

        The `url_sources` variant under which a source contributes nothing:
        no result of the tool filter's source, or no user input.

        - `type: "none"`

      - `BetaWebFetchURLSourceOnly object`

        The tool filter variant under which only the named tools' results
        contribute.

        - `type: "only"`

        - `tools: array of BetaWebFetchURLSourceToolReference`

          - `type: "tool_reference"`

          - `name: string`

      - `BetaWebFetchURLSourceExcept object`

        The tool filter variant under which every result but the named
        tools' contributes.

        - `type: "except"`

        - `tools: array of BetaWebFetchURLSourceToolReference`

          - `type: "tool_reference"`

          - `name: string`

    - `server_tool_results: optional BetaWebFetchURLSourceAll or BetaWebFetchURLSourceNone or BetaWebFetchURLSourceOnly or BetaWebFetchURLSourceExcept`

      Which server tools' results contribute fetchable URLs: "all", "none", or an only or except list of server tool names from tools[]; only web_search and web_fetch results ever contribute.

      - `BetaWebFetchURLSourceAll object`

        The `url_sources` variant under which a source contributes in
        full: every result of the tool filter's source, or all user input.

      - `BetaWebFetchURLSourceNone object`

        The `url_sources` variant under which a source contributes nothing:
        no result of the tool filter's source, or no user input.

      - `BetaWebFetchURLSourceOnly object`

        The tool filter variant under which only the named tools' results
        contribute.

      - `BetaWebFetchURLSourceExcept object`

        The tool filter variant under which every result but the named
        tools' contributes.

    - `user_input: optional BetaWebFetchURLSourceAll or BetaWebFetchURLSourceNone`

      Whether URLs in user messages are fetchable: "all" or "none".

      - `BetaWebFetchURLSourceAll object`

        The `url_sources` variant under which a source contributes in
        full: every result of the tool filter's source, or all user input.

      - `BetaWebFetchURLSourceNone object`

        The `url_sources` variant under which a source contributes nothing:
        no result of the tool filter's source, or no user input.

  - `use_cache: optional boolean`

    Whether to use cached content. Set to false to bypass the cache and fetch fresh content. Only set to false when the user explicitly requests fresh content or when fetching rapidly-changing sources.

### Beta Web Fetch Tool Result Block

- `BetaWebFetchToolResultBlock object`

  - `type: "web_fetch_tool_result"`

    default: web_fetch_tool_result

  - `content: BetaWebFetchToolResultErrorBlock or BetaWebFetchBlock`

    - `BetaWebFetchToolResultErrorBlock object`

      - `type: "web_fetch_tool_result_error"`

        default: web_fetch_tool_result_error

      - `error_code: BetaWebFetchToolResultErrorCode`

        - `"invalid_tool_input"`

        - `"url_too_long"`

        - `"url_not_allowed"`

        - `"url_not_in_prior_context"`

        - `"url_not_accessible"`

        - `"unsupported_content_type"`

        - `"too_many_requests"`

        - `"max_uses_exceeded"`

        - `"unavailable"`

        - `"content_too_large"`

    - `BetaWebFetchBlock object`

      - `type: "web_fetch_result"`

        default: web_fetch_result

      - `content: BetaDocumentBlock`

        - `type: "document"`

          default: document

        - `citations: BetaCitationConfig or null`

          Citation configuration for the document

          - `enabled: boolean`

            default: false

        - `source: BetaBase64PDFSource or BetaPlainTextSource`

          - `BetaBase64PDFSource object`

            - `type: "base64"`

            - `data: string`

              format: byte

            - `media_type: "application/pdf"`

          - `BetaPlainTextSource object`

            - `type: "text"`

            - `data: string`

            - `media_type: "text/plain"`

        - `title: string or null`

          The title of the document

      - `retrieved_at: string or null`

        ISO 8601 timestamp when the content was retrieved

      - `url: string`

        Fetched content URL

  - `tool_use_id: string`

    pattern: ^srvtoolu_[a-zA-Z0-9_]+$

  - `caller: optional BetaDirectCaller or BetaServerToolCaller or BetaServerToolCaller20260120`

    - `BetaDirectCaller object`

      Tool invocation directly from the model.

      - `type: "direct"`

    - `BetaServerToolCaller object`

      Tool invocation generated by a server-side tool.

      - `type: "code_execution_20250825"`

      - `tool_id: string`

        pattern: ^srvtoolu_[a-zA-Z0-9_]+$

    - `BetaServerToolCaller20260120 object`

      - `type: "code_execution_20260120"`

      - `tool_id: string`

        pattern: ^srvtoolu_[a-zA-Z0-9_]+$

### Beta Web Fetch Tool Result Block Param

- `BetaWebFetchToolResultBlockParam object`

  - `type: "web_fetch_tool_result"`

  - `content: BetaWebFetchToolResultErrorBlockParam or BetaWebFetchBlockParam`

    - `BetaWebFetchToolResultErrorBlockParam object`

      - `type: "web_fetch_tool_result_error"`

      - `error_code: BetaWebFetchToolResultErrorCode`

        - `"invalid_tool_input"`

        - `"url_too_long"`

        - `"url_not_allowed"`

        - `"url_not_in_prior_context"`

        - `"url_not_accessible"`

        - `"unsupported_content_type"`

        - `"too_many_requests"`

        - `"max_uses_exceeded"`

        - `"unavailable"`

        - `"content_too_large"`

    - `BetaWebFetchBlockParam object`

      - `type: "web_fetch_result"`

      - `content: BetaRequestDocumentBlock`

        - `type: "document"`

        - `source: BetaBase64PDFSource or BetaPlainTextSource or BetaContentBlockSource or 2 more`

          - `BetaBase64PDFSource object`

            - `type: "base64"`

            - `data: string`

              format: byte

            - `media_type: "application/pdf"`

          - `BetaPlainTextSource object`

            - `type: "text"`

            - `data: string`

            - `media_type: "text/plain"`

          - `BetaContentBlockSource object`

            - `type: "content"`

            - `content: string or array of BetaContentBlockSourceContent`

              - `string`

              - `BetaContentBlockSourceContent = array of BetaContentBlockSourceContent`

                - `BetaTextBlockParam object`

                  - `type: "text"`

                  - `text: string`

                    minLength: 1

                  - `cache_control: optional BetaCacheControlEphemeral or null`

                    Create a cache control breakpoint at this content block.

                    - `type: "ephemeral"`

                    - `ttl: optional "5m" or "1h"`

                      The time-to-live for the cache control breakpoint.

                      This may be one the following values:

                      - `5m`: 5 minutes
                      - `1h`: 1 hour

                      Defaults to `5m`. See [prompt caching pricing](https://platform.claude.com/docs/en/build-with-claude/prompt-caching?sdk=http) for details.

                      - `"5m"`

                      - `"1h"`

                  - `citations: optional array of BetaTextCitationParam or null`

                    - `BetaCitationCharLocationParam object`

                      - `type: "char_location"`

                      - `cited_text: string`

                      - `document_index: number`

                        minimum: 0

                      - `document_title: string or null`

                        minLength: 1, maxLength: 500

                      - `end_char_index: number`

                      - `start_char_index: number`

                        minimum: 0

                    - `BetaCitationPageLocationParam object`

                      - `type: "page_location"`

                      - `cited_text: string`

                      - `document_index: number`

                        minimum: 0

                      - `document_title: string or null`

                        minLength: 1, maxLength: 500

                      - `end_page_number: number`

                      - `start_page_number: number`

                        minimum: 1

                    - `BetaCitationContentBlockLocationParam object`

                      - `type: "content_block_location"`

                      - `cited_text: string`

                        The full text of the cited block range, concatenated.

                        Always equals the contents of `content[start_block_index:end_block_index]` joined together. The text block is the minimal citable unit; this field is never a substring of a single block. Not counted toward output tokens, and not counted toward input tokens when sent back in subsequent turns.

                      - `document_index: number`

                        minimum: 0

                      - `document_title: string or null`

                        minLength: 1, maxLength: 500

                      - `end_block_index: number`

                        Exclusive 0-based end index of the cited block range in the source's `content` array.

                        Always greater than `start_block_index`; a single-block citation has `end_block_index = start_block_index + 1`.

                      - `start_block_index: number`

                        0-based index of the first cited block in the source's `content` array.

                        minimum: 0

                    - `BetaCitationWebSearchResultLocationParam object`

                      - `type: "web_search_result_location"`

                      - `cited_text: string`

                      - `encrypted_index: string`

                      - `title: string or null`

                        minLength: 1, maxLength: 512

                      - `url: string`

                        minLength: 1

                    - `BetaCitationSearchResultLocationParam object`

                      - `type: "search_result_location"`

                      - `cited_text: string`

                        The full text of the cited block range, concatenated.

                        Always equals the contents of `content[start_block_index:end_block_index]` joined together. The text block is the minimal citable unit; this field is never a substring of a single block. Not counted toward output tokens, and not counted toward input tokens when sent back in subsequent turns.

                      - `end_block_index: number`

                        Exclusive 0-based end index of the cited block range in the source's `content` array.

                        Always greater than `start_block_index`; a single-block citation has `end_block_index = start_block_index + 1`.

                      - `search_result_index: number`

                        0-based index of the cited search result among all `search_result` content blocks in the request, in the order they appear across messages and tool results.

                        Counted separately from `document_index`; server-side web search results are not included in this count.

                        minimum: 0

                      - `source: string`

                      - `start_block_index: number`

                        0-based index of the first cited block in the source's `content` array.

                        minimum: 0

                      - `title: string or null`

                - `BetaImageBlockParam object`

                  - `type: "image"`

                  - `source: BetaBase64ImageSource or BetaURLImageSource or BetaFileImageSource`

                    - `BetaBase64ImageSource object`

                      - `type: "base64"`

                      - `data: string`

                        format: byte

                      - `media_type: "image/jpeg" or "image/png" or "image/gif" or "image/webp"`

                        - `"image/jpeg"`

                        - `"image/png"`

                        - `"image/gif"`

                        - `"image/webp"`

                    - `BetaURLImageSource object`

                      - `type: "url"`

                      - `url: string`

                    - `BetaFileImageSource object`

                      - `type: "file"`

                      - `file_id: string`

                  - `cache_control: optional BetaCacheControlEphemeral or null`

                    Create a cache control breakpoint at this content block.

                  - `transformations: optional BetaImageTransformationsParam or null`

                    Configures the transformations the server applies to this image before the model observes it. Each key names a condition the server transforms images for; its value selects the transformation applied. Omitted keys keep their default behavior, and an empty object is equivalent to omitting the field.

                    - `oversized_image: optional "downsize" or "error"`

                      What the server does when this image exceeds the model's maximum image size. `"downsize"` (the default) scales the image down to fit, which changes the dimensions the model observes without telling you. `"error"` instead rejects the request with a 400 error naming the image's dimensions and the largest dimensions that fit, so you can scale the image deliberately — your image is never silently scaled down.

                      - `"downsize"`

                      - `"error"`

          - `BetaURLPDFSource object`

            - `type: "url"`

            - `url: string`

          - `BetaFileDocumentSource object`

            - `type: "file"`

            - `file_id: string`

        - `cache_control: optional BetaCacheControlEphemeral or null`

          Create a cache control breakpoint at this content block.

        - `citations: optional BetaCitationsConfigParam or null`

          - `enabled: optional boolean`

        - `context: optional string or null`

          minLength: 1

        - `title: optional string or null`

          minLength: 1, maxLength: 500

      - `url: string`

        Fetched content URL

      - `retrieved_at: optional string or null`

        ISO 8601 timestamp when the content was retrieved

  - `tool_use_id: string`

    pattern: ^srvtoolu_[a-zA-Z0-9_]+$

  - `cache_control: optional BetaCacheControlEphemeral or null`

    Create a cache control breakpoint at this content block.

  - `caller: optional BetaDirectCaller or BetaServerToolCaller or BetaServerToolCaller20260120`

    - `BetaDirectCaller object`

      Tool invocation directly from the model.

      - `type: "direct"`

    - `BetaServerToolCaller object`

      Tool invocation generated by a server-side tool.

      - `type: "code_execution_20250825"`

      - `tool_id: string`

        pattern: ^srvtoolu_[a-zA-Z0-9_]+$

    - `BetaServerToolCaller20260120 object`

      - `type: "code_execution_20260120"`

      - `tool_id: string`

        pattern: ^srvtoolu_[a-zA-Z0-9_]+$

### Beta Web Fetch Tool Result Error Block

- `BetaWebFetchToolResultErrorBlock object`

  - `type: "web_fetch_tool_result_error"`

    default: web_fetch_tool_result_error

  - `error_code: BetaWebFetchToolResultErrorCode`

    - `"invalid_tool_input"`

    - `"url_too_long"`

    - `"url_not_allowed"`

    - `"url_not_in_prior_context"`

    - `"url_not_accessible"`

    - `"unsupported_content_type"`

    - `"too_many_requests"`

    - `"max_uses_exceeded"`

    - `"unavailable"`

    - `"content_too_large"`

### Beta Web Fetch Tool Result Error Block Param

- `BetaWebFetchToolResultErrorBlockParam object`

  - `type: "web_fetch_tool_result_error"`

  - `error_code: BetaWebFetchToolResultErrorCode`

    - `"invalid_tool_input"`

    - `"url_too_long"`

    - `"url_not_allowed"`

    - `"url_not_in_prior_context"`

    - `"url_not_accessible"`

    - `"unsupported_content_type"`

    - `"too_many_requests"`

    - `"max_uses_exceeded"`

    - `"unavailable"`

    - `"content_too_large"`

### Beta Web Fetch Tool Result Error Code

- `BetaWebFetchToolResultErrorCode = "invalid_tool_input" or "url_too_long" or "url_not_allowed" or 7 more`

  - `"invalid_tool_input"`

  - `"url_too_long"`

  - `"url_not_allowed"`

  - `"url_not_in_prior_context"`

  - `"url_not_accessible"`

  - `"unsupported_content_type"`

  - `"too_many_requests"`

  - `"max_uses_exceeded"`

  - `"unavailable"`

  - `"content_too_large"`

### Beta Web Fetch URL Source All

- `BetaWebFetchURLSourceAll object`

  The `url_sources` variant under which a source contributes in
  full: every result of the tool filter's source, or all user input.

  - `type: "all"`

### Beta Web Fetch URL Source Except

- `BetaWebFetchURLSourceExcept object`

  The tool filter variant under which every result but the named
  tools' contributes.

  - `type: "except"`

  - `tools: array of BetaWebFetchURLSourceToolReference`

    - `type: "tool_reference"`

    - `name: string`

### Beta Web Fetch URL Source None

- `BetaWebFetchURLSourceNone object`

  The `url_sources` variant under which a source contributes nothing:
  no result of the tool filter's source, or no user input.

  - `type: "none"`

### Beta Web Fetch URL Source Only

- `BetaWebFetchURLSourceOnly object`

  The tool filter variant under which only the named tools' results
  contribute.

  - `type: "only"`

  - `tools: array of BetaWebFetchURLSourceToolReference`

    - `type: "tool_reference"`

    - `name: string`

### Beta Web Fetch URL Source Tool Reference

- `BetaWebFetchURLSourceToolReference object`

  One entry of a tool filter's `tools`: it must name a tool declared
  in this request's `tools[]`.

  - `type: "tool_reference"`

  - `name: string`

### Beta Web Fetch URL Sources

- `BetaWebFetchURLSources object`

  Which sources contribute to the set of URLs web fetch may fetch.

  Each key is a tagged variant: `user_input` is `all` or `none`; the
  two tool filters are `all`, `none`, `only` (only the named tools'
  results) or `except` (every result but the named tools'). A named tool
  must be declared in this request's `tools[]`.

  - `client_tool_results: optional BetaWebFetchURLSourceAll or BetaWebFetchURLSourceNone or BetaWebFetchURLSourceOnly or BetaWebFetchURLSourceExcept`

    Which client tools' results contribute fetchable URLs: "all", "none", or an only or except list of client tool names from tools[].

    - `BetaWebFetchURLSourceAll object`

      The `url_sources` variant under which a source contributes in
      full: every result of the tool filter's source, or all user input.

      - `type: "all"`

    - `BetaWebFetchURLSourceNone object`

      The `url_sources` variant under which a source contributes nothing:
      no result of the tool filter's source, or no user input.

      - `type: "none"`

    - `BetaWebFetchURLSourceOnly object`

      The tool filter variant under which only the named tools' results
      contribute.

      - `type: "only"`

      - `tools: array of BetaWebFetchURLSourceToolReference`

        - `type: "tool_reference"`

        - `name: string`

    - `BetaWebFetchURLSourceExcept object`

      The tool filter variant under which every result but the named
      tools' contributes.

      - `type: "except"`

      - `tools: array of BetaWebFetchURLSourceToolReference`

        - `type: "tool_reference"`

        - `name: string`

  - `server_tool_results: optional BetaWebFetchURLSourceAll or BetaWebFetchURLSourceNone or BetaWebFetchURLSourceOnly or BetaWebFetchURLSourceExcept`

    Which server tools' results contribute fetchable URLs: "all", "none", or an only or except list of server tool names from tools[]; only web_search and web_fetch results ever contribute.

    - `BetaWebFetchURLSourceAll object`

      The `url_sources` variant under which a source contributes in
      full: every result of the tool filter's source, or all user input.

    - `BetaWebFetchURLSourceNone object`

      The `url_sources` variant under which a source contributes nothing:
      no result of the tool filter's source, or no user input.

    - `BetaWebFetchURLSourceOnly object`

      The tool filter variant under which only the named tools' results
      contribute.

    - `BetaWebFetchURLSourceExcept object`

      The tool filter variant under which every result but the named
      tools' contributes.

  - `user_input: optional BetaWebFetchURLSourceAll or BetaWebFetchURLSourceNone`

    Whether URLs in user messages are fetchable: "all" or "none".

    - `BetaWebFetchURLSourceAll object`

      The `url_sources` variant under which a source contributes in
      full: every result of the tool filter's source, or all user input.

    - `BetaWebFetchURLSourceNone object`

      The `url_sources` variant under which a source contributes nothing:
      no result of the tool filter's source, or no user input.

### Beta Web Search Result Block

- `BetaWebSearchResultBlock object`

  - `type: "web_search_result"`

    default: web_search_result

  - `encrypted_content: string`

  - `page_age: string or null`

  - `title: string`

  - `url: string`

### Beta Web Search Result Block Param

- `BetaWebSearchResultBlockParam object`

  - `type: "web_search_result"`

  - `encrypted_content: string`

  - `title: string`

  - `url: string`

  - `page_age: optional string or null`

### Beta Web Search Tool 20250305

- `BetaWebSearchTool20250305 object`

  - `type: "web_search_20250305"`

  - `name: "web_search"`

    Name of the tool.

    This is how the tool will be called by the model and in `tool_use` blocks.

  - `allowed_callers: optional array of "direct" or "code_execution_20250825" or "code_execution_20260120" or "code_execution_20260521"`

    - `"direct"`

    - `"code_execution_20250825"`

    - `"code_execution_20260120"`

    - `"code_execution_20260521"`

  - `allowed_domains: optional array of string or null`

    If provided, only these domains will be included in results. Cannot be used alongside `blocked_domains`.

  - `blocked_domains: optional array of string or null`

    If provided, these domains will never appear in results. Cannot be used alongside `allowed_domains`.

  - `cache_control: optional BetaCacheControlEphemeral or null`

    Create a cache control breakpoint at this content block.

    - `type: "ephemeral"`

    - `ttl: optional "5m" or "1h"`

      The time-to-live for the cache control breakpoint.

      This may be one the following values:

      - `5m`: 5 minutes
      - `1h`: 1 hour

      Defaults to `5m`. See [prompt caching pricing](https://platform.claude.com/docs/en/build-with-claude/prompt-caching?sdk=http) for details.

      - `"5m"`

      - `"1h"`

  - `defer_loading: optional boolean`

    If true, tool will not be included in initial system prompt. Only loaded when returned via tool_reference from tool search.

  - `max_uses: optional number or null`

    Maximum number of times the tool can be used in the API request.

    minimum: 1

  - `strict: optional boolean`

    When true, guarantees schema validation on tool names and inputs

  - `user_location: optional BetaUserLocation or null`

    Parameters for the user's location. Used to provide more relevant search results.

    - `type: "approximate"`

    - `city: optional string or null`

      The city of the user.

      minLength: 1, maxLength: 255

    - `country: optional string or null`

      The two letter [ISO country code](https://en.wikipedia.org/wiki/ISO_3166-1_alpha-2) of the user.

      minLength: 2, maxLength: 2

    - `region: optional string or null`

      The region of the user.

      minLength: 1, maxLength: 255

    - `timezone: optional string or null`

      The [IANA timezone](https://nodatime.org/TimeZones) of the user.

      minLength: 1, maxLength: 255

### Beta Web Search Tool 20260209

- `BetaWebSearchTool20260209 object`

  - `type: "web_search_20260209"`

  - `name: "web_search"`

    Name of the tool.

    This is how the tool will be called by the model and in `tool_use` blocks.

  - `allowed_callers: optional array of "direct" or "code_execution_20250825" or "code_execution_20260120" or "code_execution_20260521"`

    - `"direct"`

    - `"code_execution_20250825"`

    - `"code_execution_20260120"`

    - `"code_execution_20260521"`

  - `allowed_domains: optional array of string or null`

    If provided, only these domains will be included in results. Cannot be used alongside `blocked_domains`.

  - `blocked_domains: optional array of string or null`

    If provided, these domains will never appear in results. Cannot be used alongside `allowed_domains`.

  - `cache_control: optional BetaCacheControlEphemeral or null`

    Create a cache control breakpoint at this content block.

    - `type: "ephemeral"`

    - `ttl: optional "5m" or "1h"`

      The time-to-live for the cache control breakpoint.

      This may be one the following values:

      - `5m`: 5 minutes
      - `1h`: 1 hour

      Defaults to `5m`. See [prompt caching pricing](https://platform.claude.com/docs/en/build-with-claude/prompt-caching?sdk=http) for details.

      - `"5m"`

      - `"1h"`

  - `defer_loading: optional boolean`

    If true, tool will not be included in initial system prompt. Only loaded when returned via tool_reference from tool search.

  - `max_uses: optional number or null`

    Maximum number of times the tool can be used in the API request.

    minimum: 1

  - `strict: optional boolean`

    When true, guarantees schema validation on tool names and inputs

  - `user_location: optional BetaUserLocation or null`

    Parameters for the user's location. Used to provide more relevant search results.

    - `type: "approximate"`

    - `city: optional string or null`

      The city of the user.

      minLength: 1, maxLength: 255

    - `country: optional string or null`

      The two letter [ISO country code](https://en.wikipedia.org/wiki/ISO_3166-1_alpha-2) of the user.

      minLength: 2, maxLength: 2

    - `region: optional string or null`

      The region of the user.

      minLength: 1, maxLength: 255

    - `timezone: optional string or null`

      The [IANA timezone](https://nodatime.org/TimeZones) of the user.

      minLength: 1, maxLength: 255

### Beta Web Search Tool 20260318

- `BetaWebSearchTool20260318 object`

  - `type: "web_search_20260318"`

  - `name: "web_search"`

    Name of the tool.

    This is how the tool will be called by the model and in `tool_use` blocks.

  - `allowed_callers: optional array of "direct" or "code_execution_20250825" or "code_execution_20260120" or "code_execution_20260521"`

    - `"direct"`

    - `"code_execution_20250825"`

    - `"code_execution_20260120"`

    - `"code_execution_20260521"`

  - `allowed_domains: optional array of string or null`

    If provided, only these domains will be included in results. Cannot be used alongside `blocked_domains`.

  - `blocked_domains: optional array of string or null`

    If provided, these domains will never appear in results. Cannot be used alongside `allowed_domains`.

  - `cache_control: optional BetaCacheControlEphemeral or null`

    Create a cache control breakpoint at this content block.

    - `type: "ephemeral"`

    - `ttl: optional "5m" or "1h"`

      The time-to-live for the cache control breakpoint.

      This may be one the following values:

      - `5m`: 5 minutes
      - `1h`: 1 hour

      Defaults to `5m`. See [prompt caching pricing](https://platform.claude.com/docs/en/build-with-claude/prompt-caching?sdk=http) for details.

      - `"5m"`

      - `"1h"`

  - `defer_loading: optional boolean`

    If true, tool will not be included in initial system prompt. Only loaded when returned via tool_reference from tool search.

  - `max_uses: optional number or null`

    Maximum number of times the tool can be used in the API request.

    minimum: 1

  - `response_inclusion: optional "full" or "excluded"`

    How this tool's result blocks appear in the API response when the result was consumed by a completed code_execution call in the same turn. 'full' returns the complete content (default). 'excluded' drops the nested server_tool_use and result block pair entirely. Results from direct calls, or from code_execution calls that paused before completing, are always returned in full so they can be sent back on the next turn.

    - `"full"`

    - `"excluded"`

  - `strict: optional boolean`

    When true, guarantees schema validation on tool names and inputs

  - `user_location: optional BetaUserLocation or null`

    Parameters for the user's location. Used to provide more relevant search results.

    - `type: "approximate"`

    - `city: optional string or null`

      The city of the user.

      minLength: 1, maxLength: 255

    - `country: optional string or null`

      The two letter [ISO country code](https://en.wikipedia.org/wiki/ISO_3166-1_alpha-2) of the user.

      minLength: 2, maxLength: 2

    - `region: optional string or null`

      The region of the user.

      minLength: 1, maxLength: 255

    - `timezone: optional string or null`

      The [IANA timezone](https://nodatime.org/TimeZones) of the user.

      minLength: 1, maxLength: 255

### Beta Web Search Tool Request Error Object

- `BetaWebSearchToolRequestErrorObject object`

  - `type: "web_search_tool_result_error"`

  - `error_code: BetaWebSearchToolResultErrorCode`

    - `"invalid_tool_input"`

    - `"unavailable"`

    - `"max_uses_exceeded"`

    - `"too_many_requests"`

    - `"query_too_long"`

    - `"request_too_large"`

### Beta Web Search Tool Result Block

- `BetaWebSearchToolResultBlock object`

  - `type: "web_search_tool_result"`

    default: web_search_tool_result

  - `content: BetaWebSearchToolResultBlockContent`

    - `BetaWebSearchToolResultErrorObject object`

      - `type: "web_search_tool_result_error"`

        default: web_search_tool_result_error

      - `error_code: BetaWebSearchToolResultErrorCode`

        - `"invalid_tool_input"`

        - `"unavailable"`

        - `"max_uses_exceeded"`

        - `"too_many_requests"`

        - `"query_too_long"`

        - `"request_too_large"`

    - `array of BetaWebSearchResultBlock`

      - `type: "web_search_result"`

        default: web_search_result

      - `encrypted_content: string`

      - `page_age: string or null`

      - `title: string`

      - `url: string`

  - `tool_use_id: string`

    pattern: ^srvtoolu_[a-zA-Z0-9_]+$

  - `caller: optional BetaDirectCaller or BetaServerToolCaller or BetaServerToolCaller20260120`

    - `BetaDirectCaller object`

      Tool invocation directly from the model.

      - `type: "direct"`

    - `BetaServerToolCaller object`

      Tool invocation generated by a server-side tool.

      - `type: "code_execution_20250825"`

      - `tool_id: string`

        pattern: ^srvtoolu_[a-zA-Z0-9_]+$

    - `BetaServerToolCaller20260120 object`

      - `type: "code_execution_20260120"`

      - `tool_id: string`

        pattern: ^srvtoolu_[a-zA-Z0-9_]+$

### Beta Web Search Tool Result Block Content

- `BetaWebSearchToolResultBlockContent = BetaWebSearchToolResultErrorObject or array of BetaWebSearchResultBlock`

  - `BetaWebSearchToolResultErrorObject object`

    - `type: "web_search_tool_result_error"`

      default: web_search_tool_result_error

    - `error_code: BetaWebSearchToolResultErrorCode`

      - `"invalid_tool_input"`

      - `"unavailable"`

      - `"max_uses_exceeded"`

      - `"too_many_requests"`

      - `"query_too_long"`

      - `"request_too_large"`

  - `array of BetaWebSearchResultBlock`

    - `type: "web_search_result"`

      default: web_search_result

    - `encrypted_content: string`

    - `page_age: string or null`

    - `title: string`

    - `url: string`

### Beta Web Search Tool Result Block Param

- `BetaWebSearchToolResultBlockParam object`

  - `type: "web_search_tool_result"`

  - `content: BetaWebSearchToolResultBlockParamContent`

    - `ResultBlock = array of BetaWebSearchResultBlockParam`

      - `type: "web_search_result"`

      - `encrypted_content: string`

      - `title: string`

      - `url: string`

      - `page_age: optional string or null`

    - `BetaWebSearchToolRequestErrorObject object`

      - `type: "web_search_tool_result_error"`

      - `error_code: BetaWebSearchToolResultErrorCode`

        - `"invalid_tool_input"`

        - `"unavailable"`

        - `"max_uses_exceeded"`

        - `"too_many_requests"`

        - `"query_too_long"`

        - `"request_too_large"`

  - `tool_use_id: string`

    pattern: ^srvtoolu_[a-zA-Z0-9_]+$

  - `cache_control: optional BetaCacheControlEphemeral or null`

    Create a cache control breakpoint at this content block.

    - `type: "ephemeral"`

    - `ttl: optional "5m" or "1h"`

      The time-to-live for the cache control breakpoint.

      This may be one the following values:

      - `5m`: 5 minutes
      - `1h`: 1 hour

      Defaults to `5m`. See [prompt caching pricing](https://platform.claude.com/docs/en/build-with-claude/prompt-caching?sdk=http) for details.

      - `"5m"`

      - `"1h"`

  - `caller: optional BetaDirectCaller or BetaServerToolCaller or BetaServerToolCaller20260120`

    - `BetaDirectCaller object`

      Tool invocation directly from the model.

      - `type: "direct"`

    - `BetaServerToolCaller object`

      Tool invocation generated by a server-side tool.

      - `type: "code_execution_20250825"`

      - `tool_id: string`

        pattern: ^srvtoolu_[a-zA-Z0-9_]+$

    - `BetaServerToolCaller20260120 object`

      - `type: "code_execution_20260120"`

      - `tool_id: string`

        pattern: ^srvtoolu_[a-zA-Z0-9_]+$

### Beta Web Search Tool Result Block Param Content

- `BetaWebSearchToolResultBlockParamContent = array of BetaWebSearchResultBlockParam or BetaWebSearchToolRequestErrorObject`

  - `ResultBlock = array of BetaWebSearchResultBlockParam`

    - `type: "web_search_result"`

    - `encrypted_content: string`

    - `title: string`

    - `url: string`

    - `page_age: optional string or null`

  - `BetaWebSearchToolRequestErrorObject object`

    - `type: "web_search_tool_result_error"`

    - `error_code: BetaWebSearchToolResultErrorCode`

      - `"invalid_tool_input"`

      - `"unavailable"`

      - `"max_uses_exceeded"`

      - `"too_many_requests"`

      - `"query_too_long"`

      - `"request_too_large"`

### Beta Web Search Tool Result Error Code

- `BetaWebSearchToolResultErrorCode = "invalid_tool_input" or "unavailable" or "max_uses_exceeded" or 3 more`

  - `"invalid_tool_input"`

  - `"unavailable"`

  - `"max_uses_exceeded"`

  - `"too_many_requests"`

  - `"query_too_long"`

  - `"request_too_large"`

### Beta Web Search Tool Result Error Object

- `BetaWebSearchToolResultErrorObject object`

  - `type: "web_search_tool_result_error"`

    default: web_search_tool_result_error

  - `error_code: BetaWebSearchToolResultErrorCode`

    - `"invalid_tool_input"`

    - `"unavailable"`

    - `"max_uses_exceeded"`

    - `"too_many_requests"`

    - `"query_too_long"`

    - `"request_too_large"`

## Errors

### resumption_request_changed

HTTP status 400

- `error_code: "resumption_request_changed"`

  The request differs from the paused request in a field that it must keep, or the blocks you appended are not the complete blocks returned before the pause. The message names the first field that differs. Send the same value, or the complete blocks.

  - `details: BetaResumptionRequestChangedErrorDetails`

    - `error_code: "resumption_request_changed"`

### resumption_token_invalid

HTTP status 400

- `error_code: "resumption_token_invalid"`

  `resumption.token` is malformed or was not issued by Anthropic. Send the token from the paused response, unchanged.

  - `details: BetaResumptionTokenInvalidErrorDetails`

    - `error_code: "resumption_token_invalid"`

### resumption_token_required

HTTP status 400

- `error_code: "resumption_token_required"`

  With `resumption` enabled, only a token can continue this response. Send the token from the paused response. If it has no token, start a new turn or disable `resumption`.

  - `details: BetaResumptionTokenRequiredErrorDetails`

    - `error_code: "resumption_token_required"`

### resumption_token_unusable

HTTP status 400

- `error_code: "resumption_token_unusable"`

  The request could not continue from `resumption.token`. To start a new turn, remove the token and the blocks you appended, or on a Thread, create a new Thread.

  - `details: BetaResumptionTokenUnusableErrorDetails`

    - `error_code: "resumption_token_unusable"`

### resumption_token_check_unavailable

HTTP status 529

- `error_code: "resumption_token_check_unavailable"`

  The server cannot check `resumption.token`, for a temporary reason. The token stays usable. Send the same request again.

  - `details: BetaResumptionTokenCheckUnavailableErrorDetails`

    - `error_code: "resumption_token_check_unavailable"`

## Messages › Batches

### Create a Message Batch

**POST** `/v1/messages/batches`

Send a batch of Message creation requests.

The Message Batches API can be used to process multiple Messages API requests at once. Once a Message Batch is created, it begins processing immediately. Batches can take up to 24 hours to complete.

Learn more about the Message Batches API in our [user guide](https://platform.claude.com/docs/en/build-with-claude/batch-processing?sdk=http)

#### Headers

- `"anthropic-version": optional string`

  The version of the Claude API you want to use.

  Read more about versioning and our version history [here](https://platform.claude.com/docs/en/api/versioning?sdk=http).

- `"anthropic-beta": optional array of AnthropicBeta`

  Optional header to specify the beta version(s) you want to use.

  - `string`

  - `"computer-use-2024-10-22"`

  - `"computer-use-2025-01-24"`

  - `"output-128k-2025-02-19"`

  - `"mcp-client-2025-04-04"`

  - `"mcp-client-2025-11-20"`

  - `"dev-full-thinking-2025-05-14"`

  - `"interleaved-thinking-2025-05-14"`

  - `"code-execution-2025-05-22"`

  - `"context-1m-2025-08-07"`

  - `"context-management-2025-06-27"`

  - `"model-context-window-exceeded-2025-08-26"`

  - `"fast-mode-2026-02-01"`

  - `"output-300k-2026-03-24"`

  - `"user-profiles-2026-03-24"`

  - `"user-profiles-2026-08-18"`

  - `"user-profiles-2026-09-04"`

  - `"advisor-tool-2026-03-01"`

  - `"managed-agents-2026-04-01"`

  - `"dreaming-2026-04-21"`

  - `"thinking-token-count-2026-05-13"`

  - `"server-side-fallback-2026-06-01"`

  - `"server-side-fallback-2026-07-01"`

  - `"fallback-credit-2026-06-01"`

  - `"fallback-credit-2026-07-01"`

  - `"agent-memory-2026-07-22"`

  - `"mid-conversation-tool-changes-2026-07-01"`

  - `"compact-2026-01-12"`

  - `"computer-use-2025-11-24"`

  - `"mcp-tunnels-2026-06-22"`

  - `"structured-outputs-2025-11-13"`

  - `"task-budgets-2026-03-13"`

  - `"thinking-display-updates-2026-08-18"`

  - `"mid-conversation-output-config-2026-07-01"`

  - `"thinking-binding-controls-2026-08-01"`

  - `"mid-conversation-system-clear-at-2026-08-21"`

  - `"compact-2026-09-04"`

  - `"inline-tools-2026-09-15"`

  - `"mcp-client-2026-09-15"`

  - `"ce-plugins-2026-09-01"`

  - `"spend-limit-reads-2026-09-26"`

  - `"telemetry-destinations-2026-08-11"`

  - `"webhooks-2026-10-07"`

  - `"admin-user-sign-out-2026-10-08"`

  - `"message-threads-2026-08-12"`

  - `"analytics-usage-cost-2026-08-24"`

  - `"experimental-claude-tag-2026-10-21"`

  - `"admin-ip-allowlist-2026-10-22"`

  - `"ce-claude-code-managed-settings-2026-10-06"`

  - `"ce-connectors-2026-09-16"`

  - `"ce-project-tags-2026-10-09"`

  - `"efs-2026-10-01"`

  - `"google-managed-data-controls-2026-09-01"`

  - `"mcp-client-2026-11-21"`

  - `"platform-efs-attestation-2026-11-05"`

  - `"resumption-2026-10-08"`

  - `"thinking-display-titles-2026-12-01"`

  - `"user-profiles-billing-2026-10-01"`

- `"anthropic-user-profile-id": optional string`

  The user profile ID to attribute the requests in this batch to. Use when acting on behalf of a party other than your organization. Applies to every request in the batch; an individual request whose `user_profile_id` body field conflicts with this header is errored.

- `"anthropic-workspace-id": optional string`

  Optional header to select the Workspace for this request. The value is a Workspace ID (for example, `wrkspc_011CZkZaBF1tNoB5wlCeusgy`).

  Only needed for credentials that can act on more than one Workspace. A credential that belongs to a specific Workspace may omit it; if sent, it must match that Workspace.

#### Body parameters

- `requests: array of object`

  List of requests for prompt completion. Each is an individual request to create a Message.

  minItems: 1, maxItems: 100000

  - `custom_id: string`

    Developer-provided ID created for each request in a Message Batch. Useful for matching results to requests, as results may be given out of request order.

    Must be unique for each request within the Message Batch.

    minLength: 1, maxLength: 64, pattern: ^[a-zA-Z0-9_-]{1,64}$

  - `params: object`

    Messages API creation parameters for the individual request.

    See the [Messages API reference](https://platform.claude.com/docs/en/api/messages?sdk=http) for full documentation on available parameters.

    - `max_tokens: number`

      The maximum number of tokens to generate before stopping.

      Note that our models may stop _before_ reaching this maximum. The limit applies to each call to the requested model. A request that uses server tools can call the model more than once, so `usage.output_tokens` can exceed `max_tokens`.

      Set to `0` to populate the [prompt cache](https://platform.claude.com/docs/en/build-with-claude/prompt-caching?sdk=http#pre-warming-the-cache) without generating a response.

      Different models have different maximum values for this parameter.  See [models](https://platform.claude.com/docs/en/about-claude/models/overview?sdk=http) for details.

      minimum: 0

    - `messages: array of BetaMessageParam`

      Input messages.

      Our models are trained to operate on alternating `user` and `assistant` conversational turns. When creating a new `Message`, you specify the prior conversational turns with the `messages` parameter, and the model then generates the next `Message` in the conversation. Consecutive `user` or `assistant` turns in your request will be combined into a single turn.

      Each input message must be an object with a `role` and `content`. You can specify a single `user`-role message, or you can include multiple `user` and `assistant` messages.

      If the final message uses the `assistant` role, the response content will continue immediately from the content in that message. This can be used to constrain part of the model's response. This is called prefill. On models that don't support prefill, creating a message that ends with a partial `assistant` response returns a 400 error. See [Prefill not supported](https://platform.claude.com/docs/en/api/errors?sdk=http#prefill-not-supported).

      Example with a single `user` message:

      ```json
      [{"role": "user", "content": "Hello, Claude"}]
      ```

      Example with multiple conversational turns:

      ```json
      [
        {"role": "user", "content": "Hello there."},
        {"role": "assistant", "content": "Hi, I'm Claude. How can I help you?"},
        {"role": "user", "content": "Can you explain LLMs in plain English?"},
      ]
      ```

      Example with a partially-filled response from Claude, for models that support prefill:

      ```json
      [
        {"role": "user", "content": "What's the Greek name for Sun? (A) Sol (B) Helios (C) Sun"},
        {"role": "assistant", "content": "The best answer is ("},
      ]
      ```

      Each input message `content` may be either a single `string` or an array of content blocks, where each block has a specific `type`. Using a `string` for `content` is shorthand for an array of one content block of type `"text"`. The following input messages are equivalent:

      ```json
      {"role": "user", "content": "Hello, Claude"}
      ```

      ```json
      {"role": "user", "content": [{"type": "text", "text": "Hello, Claude"}]}
      ```

      See [input examples](https://platform.claude.com/docs/en/build-with-claude/working-with-messages?sdk=http).

      Note that if you want to include a [system prompt](https://platform.claude.com/docs/en/build-with-claude/prompt-engineering/claude-prompting-best-practices?sdk=http#give-claude-a-role), you can use the top-level `system` parameter.

      There is a limit of 100,000 messages in a single request.

      - `BetaUserMessageParam object`

        - `content: BetaMessageContentParam`

          - `string`

          - `array of BetaContentBlockParam`

            - `BetaTextBlockParam object`

              - `type: "text"`

              - `text: string`

                minLength: 1

              - `cache_control: optional BetaCacheControlEphemeral or null`

                Create a cache control breakpoint at this content block.

                - `type: "ephemeral"`

                - `ttl: optional "5m" or "1h"`

                  The time-to-live for the cache control breakpoint.

                  This may be one the following values:

                  - `5m`: 5 minutes
                  - `1h`: 1 hour

                  Defaults to `5m`. See [prompt caching pricing](https://platform.claude.com/docs/en/build-with-claude/prompt-caching?sdk=http) for details.

                  - `"5m"`

                  - `"1h"`

              - `citations: optional array of BetaTextCitationParam or null`

                - `BetaCitationCharLocationParam object`

                  - `type: "char_location"`

                  - `cited_text: string`

                  - `document_index: number`

                    minimum: 0

                  - `document_title: string or null`

                    minLength: 1, maxLength: 500

                  - `end_char_index: number`

                  - `start_char_index: number`

                    minimum: 0

                - `BetaCitationPageLocationParam object`

                  - `type: "page_location"`

                  - `cited_text: string`

                  - `document_index: number`

                    minimum: 0

                  - `document_title: string or null`

                    minLength: 1, maxLength: 500

                  - `end_page_number: number`

                  - `start_page_number: number`

                    minimum: 1

                - `BetaCitationContentBlockLocationParam object`

                  - `type: "content_block_location"`

                  - `cited_text: string`

                    The full text of the cited block range, concatenated.

                    Always equals the contents of `content[start_block_index:end_block_index]` joined together. The text block is the minimal citable unit; this field is never a substring of a single block. Not counted toward output tokens, and not counted toward input tokens when sent back in subsequent turns.

                  - `document_index: number`

                    minimum: 0

                  - `document_title: string or null`

                    minLength: 1, maxLength: 500

                  - `end_block_index: number`

                    Exclusive 0-based end index of the cited block range in the source's `content` array.

                    Always greater than `start_block_index`; a single-block citation has `end_block_index = start_block_index + 1`.

                  - `start_block_index: number`

                    0-based index of the first cited block in the source's `content` array.

                    minimum: 0

                - `BetaCitationWebSearchResultLocationParam object`

                  - `type: "web_search_result_location"`

                  - `cited_text: string`

                  - `encrypted_index: string`

                  - `title: string or null`

                    minLength: 1, maxLength: 512

                  - `url: string`

                    minLength: 1

                - `BetaCitationSearchResultLocationParam object`

                  - `type: "search_result_location"`

                  - `cited_text: string`

                    The full text of the cited block range, concatenated.

                    Always equals the contents of `content[start_block_index:end_block_index]` joined together. The text block is the minimal citable unit; this field is never a substring of a single block. Not counted toward output tokens, and not counted toward input tokens when sent back in subsequent turns.

                  - `end_block_index: number`

                    Exclusive 0-based end index of the cited block range in the source's `content` array.

                    Always greater than `start_block_index`; a single-block citation has `end_block_index = start_block_index + 1`.

                  - `search_result_index: number`

                    0-based index of the cited search result among all `search_result` content blocks in the request, in the order they appear across messages and tool results.

                    Counted separately from `document_index`; server-side web search results are not included in this count.

                    minimum: 0

                  - `source: string`

                  - `start_block_index: number`

                    0-based index of the first cited block in the source's `content` array.

                    minimum: 0

                  - `title: string or null`

            - `BetaImageBlockParam object`

              - `type: "image"`

              - `source: BetaBase64ImageSource or BetaURLImageSource or BetaFileImageSource`

                - `BetaBase64ImageSource object`

                  - `type: "base64"`

                  - `data: string`

                    format: byte

                  - `media_type: "image/jpeg" or "image/png" or "image/gif" or "image/webp"`

                    - `"image/jpeg"`

                    - `"image/png"`

                    - `"image/gif"`

                    - `"image/webp"`

                - `BetaURLImageSource object`

                  - `type: "url"`

                  - `url: string`

                - `BetaFileImageSource object`

                  - `type: "file"`

                  - `file_id: string`

              - `cache_control: optional BetaCacheControlEphemeral or null`

                Create a cache control breakpoint at this content block.

              - `transformations: optional BetaImageTransformationsParam or null`

                Configures the transformations the server applies to this image before the model observes it. Each key names a condition the server transforms images for; its value selects the transformation applied. Omitted keys keep their default behavior, and an empty object is equivalent to omitting the field.

                - `oversized_image: optional "downsize" or "error"`

                  What the server does when this image exceeds the model's maximum image size. `"downsize"` (the default) scales the image down to fit, which changes the dimensions the model observes without telling you. `"error"` instead rejects the request with a 400 error naming the image's dimensions and the largest dimensions that fit, so you can scale the image deliberately — your image is never silently scaled down.

                  - `"downsize"`

                  - `"error"`

            - `BetaRequestDocumentBlock object`

              - `type: "document"`

              - `source: BetaBase64PDFSource or BetaPlainTextSource or BetaContentBlockSource or 2 more`

                - `BetaBase64PDFSource object`

                  - `type: "base64"`

                  - `data: string`

                    format: byte

                  - `media_type: "application/pdf"`

                - `BetaPlainTextSource object`

                  - `type: "text"`

                  - `data: string`

                  - `media_type: "text/plain"`

                - `BetaContentBlockSource object`

                  - `type: "content"`

                  - `content: string or array of BetaContentBlockSourceContent`

                    - `string`

                    - `BetaContentBlockSourceContent = array of BetaContentBlockSourceContent`

                      - `BetaTextBlockParam object`

                      - `BetaImageBlockParam object`

                - `BetaURLPDFSource object`

                  - `type: "url"`

                  - `url: string`

                - `BetaFileDocumentSource object`

                  - `type: "file"`

                  - `file_id: string`

              - `cache_control: optional BetaCacheControlEphemeral or null`

                Create a cache control breakpoint at this content block.

              - `citations: optional BetaCitationsConfigParam or null`

                - `enabled: optional boolean`

              - `context: optional string or null`

                minLength: 1

              - `title: optional string or null`

                minLength: 1, maxLength: 500

            - `BetaSearchResultBlockParam object`

              - `type: "search_result"`

              - `content: array of BetaTextBlockParam`

                - `type: "text"`

                - `text: string`

                  minLength: 1

                - `cache_control: optional BetaCacheControlEphemeral or null`

                  Create a cache control breakpoint at this content block.

                - `citations: optional array of BetaTextCitationParam or null`

              - `source: string`

              - `title: string`

              - `cache_control: optional BetaCacheControlEphemeral or null`

                Create a cache control breakpoint at this content block.

              - `citations: optional BetaCitationsConfigParam`

            - `BetaThinkingBlockParam object`

              - `type: "thinking"`

              - `signature: string`

                The `signature` value of this thinking block, exactly as returned by the API in a previous response. Used to verify that the block was generated by Claude.

                Thinking blocks must be passed back unmodified and in their original order; a modified block results in a 400 `invalid_request_error`.

              - `thinking: string`

                The `thinking` text of this block as returned by the API.

            - `BetaRedactedThinkingBlockParam object`

              - `type: "redacted_thinking"`

              - `data: string`

                The `data` value of this redacted thinking block, exactly as returned by the API in a previous response. Opaque and encrypted; pass it back unchanged.

            - `BetaToolUseBlockParam object`

              - `type: "tool_use"`

              - `id: string`

                pattern: ^[a-zA-Z0-9_-]+$

              - `input: map[unknown]`

              - `name: string`

                minLength: 1, maxLength: 200

              - `cache_control: optional BetaCacheControlEphemeral or null`

                Create a cache control breakpoint at this content block.

              - `caller: optional BetaDirectCaller or BetaServerToolCaller or BetaServerToolCaller20260120`

                - `BetaDirectCaller object`

                  Tool invocation directly from the model.

                  - `type: "direct"`

                - `BetaServerToolCaller object`

                  Tool invocation generated by a server-side tool.

                  - `type: "code_execution_20250825"`

                  - `tool_id: string`

                    pattern: ^srvtoolu_[a-zA-Z0-9_]+$

                - `BetaServerToolCaller20260120 object`

                  - `type: "code_execution_20260120"`

                  - `tool_id: string`

                    pattern: ^srvtoolu_[a-zA-Z0-9_]+$

              - `toolset_name: optional string or null`

                For a toolset member tool_use, the toolset family this member belongs to.

                minLength: 1, maxLength: 64, pattern: ^[a-zA-Z0-9_-]+$

            - `BetaToolResultBlockParam object`

              - `type: "tool_result"`

              - `tool_use_id: string`

                pattern: ^[a-zA-Z0-9_-]+$

              - `cache_control: optional BetaCacheControlEphemeral or null`

                Create a cache control breakpoint at this content block.

              - `content: optional string or array of BetaTextBlockParam or BetaImageBlockParam or BetaSearchResultBlockParam or 3 more`

                - `string`

                - `array of BetaTextBlockParam or BetaImageBlockParam or BetaSearchResultBlockParam or 3 more`

                  - `BetaTextBlockParam object`

                  - `BetaImageBlockParam object`

                  - `BetaSearchResultBlockParam object`

                  - `BetaRequestDocumentBlock object`

                  - `BetaToolReferenceBlockParam object`

                    Tool reference block that can be included in tool_result content.

                    - `type: "tool_reference"`

                    - `tool_name: string`

                      minLength: 1, maxLength: 256, pattern: ^[a-zA-Z0-9_-]{1,256}$

                    - `cache_control: optional BetaCacheControlEphemeral or null`

                      Create a cache control breakpoint at this content block.

                  - `BetaBrowserStateBlockParam object`

                    The caller's browser state after a browser toolset member call —
                    the full inventory of open tabs, which tab is active, and any side
                    effects (tabs opened, download state changes) the call produced.

                    At most one per `tool_result`, only on a non-error result answering a
                    browser toolset member `tool_use`. The server renders the
                    model-visible text from it; the model never sees the raw fields.

                    - `type: "browser_state"`

                    - `tabs: array of BetaBrowserStateTabEntry`

                      All tabs open in the browser after this call — the full inventory, not a delta. May be empty. Whenever non-empty, exactly one entry carries `active: true`.

                      maxItems: 100

                      - `tab_id: string`

                        The caller-assigned identifier for this tab, unique within the inventory.

                        minLength: 1, maxLength: 4096, pattern: ^[^\x00-\x1f\x7f-\x9f\u2028\u2029]*$

                      - `title: string`

                        The title of the page the tab is showing. May be empty.

                        maxLength: 4096, pattern: ^[^\x00-\x1f\x7f-\x9f\u2028\u2029]*$

                      - `url: string`

                        The URL of the page the tab is showing. May be empty.

                        maxLength: 4096, pattern: ^[^\x00-\x1f\x7f-\x9f\u2028\u2029]*$

                      - `active: optional boolean`

                        Whether this tab is the active tab after this call. Whenever `tabs` is non-empty, exactly one entry is marked `active: true`.

                    - `cache_control: optional BetaCacheControlEphemeral or null`

                      Create a cache control breakpoint at this content block.

                    - `state_changes: optional array of BetaBrowserStateChange or null`

                      Tabs opened and download state changes during this call. "Nothing to report" is expressed by omitting the field, never by an empty list.

                      minItems: 1, maxItems: 200

                      - `BetaBrowserStateChangeTabOpened object`

                        A tab this call's execution opened that remains open at its end —
                        the creation delta of the `tabs` inventory, not an event log.

                        Carries only the `tab_id`; the tab's `title` and `url` live on its
                        `tabs` entry, which must include the same `tab_id`. A tab opened
                        during a failed call gets no deferred `tab_opened`; it simply appears
                        in the next result's `tabs` inventory.

                        - `type: "tab_opened"`

                        - `tab_id: string`

                          The `tab_id` of the opened tab, present in `tabs`.

                          minLength: 1, maxLength: 4096, pattern: ^[^\x00-\x1f\x7f-\x9f\u2028\u2029]*$

                      - `BetaBrowserStateChangeDownloadStarted object`

                        A file download that started during this call.

                        - `type: "download_started"`

                        - `download_id: string`

                          The caller-assigned identifier for this download, stable across the state changes reporting it.

                          minLength: 1, maxLength: 4096, pattern: ^[^\x00-\x1f\x7f-\x9f\u2028\u2029]*$

                        - `url: string`

                          The final post-redirect URL the download was served from.

                          maxLength: 4096, pattern: ^[^\x00-\x1f\x7f-\x9f\u2028\u2029]*$

                      - `BetaBrowserStateChangeDownloadCompleted object`

                        A file download that finished during this call, reported with the
                        same `download_id` as its `download_started` — or without a prior
                        `download_started`, when the download finished during the call that
                        started it (at most one state change per `download_id` per result).

                        - `type: "download_completed"`

                        - `download_id: string`

                          The caller-assigned identifier for this download, stable across the state changes reporting it.

                          minLength: 1, maxLength: 4096, pattern: ^[^\x00-\x1f\x7f-\x9f\u2028\u2029]*$

                        - `url: string`

                          The final post-redirect URL the download was served from.

                          maxLength: 4096, pattern: ^[^\x00-\x1f\x7f-\x9f\u2028\u2029]*$

                        - `path: optional string or null`

                          Where the executor saved the file, on the executor's filesystem. Only included when another tool in the same environment can read the file at that path.

                          maxLength: 4096, pattern: ^[^\x00-\x1f\x7f-\x9f\u2028\u2029]*$

                        - `size_bytes: optional number or null`

                          The completed download's size.

                          minimum: 0

                      - `BetaBrowserStateChangeDownloadFailed object`

                        A file download that failed — or was cancelled — during this call.

                        - `type: "download_failed"`

                        - `download_id: string`

                          The caller-assigned identifier for this download, stable across the state changes reporting it.

                          minLength: 1, maxLength: 4096, pattern: ^[^\x00-\x1f\x7f-\x9f\u2028\u2029]*$

                        - `url: string`

                          The final post-redirect URL the download was served from.

                          maxLength: 4096, pattern: ^[^\x00-\x1f\x7f-\x9f\u2028\u2029]*$

                        - `error: optional string or null`

                          The failure or cancellation detail, when known.

                          maxLength: 4096, pattern: ^[^\x00-\x1f\x7f-\x9f\u2028\u2029]*$

              - `is_error: optional boolean`

              - `status: optional "running" or "completed" or "failed"`

                The state of the tool call after this result. `running` keeps the call open, so that later `user` messages can send more results for it. `running` works only for a call to a custom tool that the request defines, and only when the model made that call directly, not from code execution. The request must then declare the `wait_20261101` tool. `completed` and `failed` end the call, and `failed` means the same as `is_error: true`. `status` and `is_error` cannot be sent together. Without `status`, the call ends as `failed` if `is_error` is true, and as `completed` otherwise.

                - `"running"`

                - `"completed"`

                - `"failed"`

              - `toolset_name: optional string or null`

                For a toolset member tool_result, the toolset family of the paired tool_use.

                minLength: 1, maxLength: 64, pattern: ^[a-zA-Z0-9_-]+$

            - `BetaServerToolUseBlockParam object`

              - `type: "server_tool_use"`

              - `id: string`

                pattern: ^srvtoolu_[a-zA-Z0-9_]+$

              - `input: map[unknown]`

              - `name: "advisor" or "web_search" or "web_fetch" or 5 more`

                - `"advisor"`

                - `"web_search"`

                - `"web_fetch"`

                - `"code_execution"`

                - `"bash_code_execution"`

                - `"text_editor_code_execution"`

                - `"tool_search_tool_regex"`

                - `"tool_search_tool_bm25"`

              - `cache_control: optional BetaCacheControlEphemeral or null`

                Create a cache control breakpoint at this content block.

              - `caller: optional BetaDirectCaller or BetaServerToolCaller or BetaServerToolCaller20260120`

                - `BetaDirectCaller object`

                  Tool invocation directly from the model.

                - `BetaServerToolCaller object`

                  Tool invocation generated by a server-side tool.

                - `BetaServerToolCaller20260120 object`

            - `BetaWebSearchToolResultBlockParam object`

              - `type: "web_search_tool_result"`

              - `content: BetaWebSearchToolResultBlockParamContent`

                - `ResultBlock = array of BetaWebSearchResultBlockParam`

                  - `type: "web_search_result"`

                  - `encrypted_content: string`

                  - `title: string`

                  - `url: string`

                  - `page_age: optional string or null`

                - `BetaWebSearchToolRequestErrorObject object`

                  - `type: "web_search_tool_result_error"`

                  - `error_code: BetaWebSearchToolResultErrorCode`

                    - `"invalid_tool_input"`

                    - `"unavailable"`

                    - `"max_uses_exceeded"`

                    - `"too_many_requests"`

                    - `"query_too_long"`

                    - `"request_too_large"`

              - `tool_use_id: string`

                pattern: ^srvtoolu_[a-zA-Z0-9_]+$

              - `cache_control: optional BetaCacheControlEphemeral or null`

                Create a cache control breakpoint at this content block.

              - `caller: optional BetaDirectCaller or BetaServerToolCaller or BetaServerToolCaller20260120`

                - `BetaDirectCaller object`

                  Tool invocation directly from the model.

                - `BetaServerToolCaller object`

                  Tool invocation generated by a server-side tool.

                - `BetaServerToolCaller20260120 object`

            - `BetaWebFetchToolResultBlockParam object`

              - `type: "web_fetch_tool_result"`

              - `content: BetaWebFetchToolResultErrorBlockParam or BetaWebFetchBlockParam`

                - `BetaWebFetchToolResultErrorBlockParam object`

                  - `type: "web_fetch_tool_result_error"`

                  - `error_code: BetaWebFetchToolResultErrorCode`

                    - `"invalid_tool_input"`

                    - `"url_too_long"`

                    - `"url_not_allowed"`

                    - `"url_not_in_prior_context"`

                    - `"url_not_accessible"`

                    - `"unsupported_content_type"`

                    - `"too_many_requests"`

                    - `"max_uses_exceeded"`

                    - `"unavailable"`

                    - `"content_too_large"`

                - `BetaWebFetchBlockParam object`

                  - `type: "web_fetch_result"`

                  - `content: BetaRequestDocumentBlock`

                  - `url: string`

                    Fetched content URL

                  - `retrieved_at: optional string or null`

                    ISO 8601 timestamp when the content was retrieved

              - `tool_use_id: string`

                pattern: ^srvtoolu_[a-zA-Z0-9_]+$

              - `cache_control: optional BetaCacheControlEphemeral or null`

                Create a cache control breakpoint at this content block.

              - `caller: optional BetaDirectCaller or BetaServerToolCaller or BetaServerToolCaller20260120`

                - `BetaDirectCaller object`

                  Tool invocation directly from the model.

                - `BetaServerToolCaller object`

                  Tool invocation generated by a server-side tool.

                - `BetaServerToolCaller20260120 object`

            - `BetaAdvisorToolResultBlockParam object`

              - `type: "advisor_tool_result"`

              - `content: BetaAdvisorToolResultErrorParam or BetaAdvisorResultBlockParam or BetaAdvisorRedactedResultBlockParam`

                - `BetaAdvisorToolResultErrorParam object`

                  - `type: "advisor_tool_result_error"`

                  - `error_code: "max_uses_exceeded" or "prompt_too_long" or "too_many_requests" or 4 more`

                    - `"max_uses_exceeded"`

                    - `"prompt_too_long"`

                    - `"too_many_requests"`

                    - `"overloaded"`

                    - `"unavailable"`

                    - `"execution_time_exceeded"`

                    - `"model_not_found"`

                - `BetaAdvisorResultBlockParam object`

                  - `type: "advisor_result"`

                  - `text: string`

                  - `stop_reason: optional string or null`

                - `BetaAdvisorRedactedResultBlockParam object`

                  - `type: "advisor_redacted_result"`

                  - `encrypted_content: string`

                    Opaque blob produced by a prior response; must be round-tripped verbatim.

                  - `stop_reason: optional string or null`

              - `tool_use_id: string`

                pattern: ^srvtoolu_[a-zA-Z0-9_]+$

              - `cache_control: optional BetaCacheControlEphemeral or null`

                Create a cache control breakpoint at this content block.

            - `BetaCodeExecutionToolResultBlockParam object`

              - `type: "code_execution_tool_result"`

              - `content: BetaCodeExecutionToolResultBlockParamContent`

                - `BetaCodeExecutionToolResultErrorParam object`

                  - `type: "code_execution_tool_result_error"`

                  - `error_code: BetaCodeExecutionToolResultErrorCode`

                    - `"invalid_tool_input"`

                    - `"unavailable"`

                    - `"too_many_requests"`

                    - `"execution_time_exceeded"`

                - `BetaCodeExecutionResultBlockParam object`

                  - `type: "code_execution_result"`

                  - `content: array of BetaCodeExecutionOutputBlockParam`

                    - `type: "code_execution_output"`

                    - `file_id: string`

                  - `return_code: number`

                  - `stderr: string`

                  - `stdout: string`

                - `BetaEncryptedCodeExecutionResultBlockParam object`

                  The output and exit code of Python code that Claude ran with the code execution tool, with standard output in encrypted form, sent back in a later request.

                  - `type: "encrypted_code_execution_result"`

                  - `content: array of BetaCodeExecutionOutputBlockParam`

                    - `type: "code_execution_output"`

                    - `file_id: string`

                  - `encrypted_stdout: string`

                  - `return_code: number`

                  - `stderr: string`

              - `tool_use_id: string`

                pattern: ^srvtoolu_[a-zA-Z0-9_]+$

              - `cache_control: optional BetaCacheControlEphemeral or null`

                Create a cache control breakpoint at this content block.

            - `BetaBashCodeExecutionToolResultBlockParam object`

              - `type: "bash_code_execution_tool_result"`

              - `content: BetaBashCodeExecutionToolResultErrorParam or BetaBashCodeExecutionResultBlockParam`

                - `BetaBashCodeExecutionToolResultErrorParam object`

                  - `type: "bash_code_execution_tool_result_error"`

                  - `error_code: "invalid_tool_input" or "unavailable" or "too_many_requests" or 2 more`

                    - `"invalid_tool_input"`

                    - `"unavailable"`

                    - `"too_many_requests"`

                    - `"execution_time_exceeded"`

                    - `"output_file_too_large"`

                - `BetaBashCodeExecutionResultBlockParam object`

                  - `type: "bash_code_execution_result"`

                  - `content: array of BetaBashCodeExecutionOutputBlockParam`

                    - `type: "bash_code_execution_output"`

                    - `file_id: string`

                  - `return_code: number`

                  - `stderr: string`

                  - `stdout: string`

              - `tool_use_id: string`

                pattern: ^srvtoolu_[a-zA-Z0-9_]+$

              - `cache_control: optional BetaCacheControlEphemeral or null`

                Create a cache control breakpoint at this content block.

            - `BetaTextEditorCodeExecutionToolResultBlockParam object`

              - `type: "text_editor_code_execution_tool_result"`

              - `content: BetaTextEditorCodeExecutionToolResultErrorParam or BetaTextEditorCodeExecutionViewResultBlockParam or BetaTextEditorCodeExecutionCreateResultBlockParam or BetaTextEditorCodeExecutionStrReplaceResultBlockParam`

                - `BetaTextEditorCodeExecutionToolResultErrorParam object`

                  - `type: "text_editor_code_execution_tool_result_error"`

                  - `error_code: "invalid_tool_input" or "unavailable" or "too_many_requests" or 2 more`

                    - `"invalid_tool_input"`

                    - `"unavailable"`

                    - `"too_many_requests"`

                    - `"execution_time_exceeded"`

                    - `"file_not_found"`

                  - `error_message: optional string or null`

                - `BetaTextEditorCodeExecutionViewResultBlockParam object`

                  - `type: "text_editor_code_execution_view_result"`

                  - `content: string`

                  - `file_type: "text" or "image" or "pdf"`

                    - `"text"`

                    - `"image"`

                    - `"pdf"`

                  - `num_lines: optional number or null`

                  - `start_line: optional number or null`

                  - `total_lines: optional number or null`

                - `BetaTextEditorCodeExecutionCreateResultBlockParam object`

                  - `type: "text_editor_code_execution_create_result"`

                  - `is_file_update: boolean`

                - `BetaTextEditorCodeExecutionStrReplaceResultBlockParam object`

                  - `type: "text_editor_code_execution_str_replace_result"`

                  - `lines: optional array of string or null`

                  - `new_lines: optional number or null`

                  - `new_start: optional number or null`

                  - `old_lines: optional number or null`

                  - `old_start: optional number or null`

              - `tool_use_id: string`

                pattern: ^srvtoolu_[a-zA-Z0-9_]+$

              - `cache_control: optional BetaCacheControlEphemeral or null`

                Create a cache control breakpoint at this content block.

            - `BetaToolSearchToolResultBlockParam object`

              - `type: "tool_search_tool_result"`

              - `content: BetaToolSearchToolResultErrorParam or BetaToolSearchToolSearchResultBlockParam`

                - `BetaToolSearchToolResultErrorParam object`

                  - `type: "tool_search_tool_result_error"`

                  - `error_code: "invalid_tool_input" or "unavailable" or "too_many_requests" or "execution_time_exceeded"`

                    - `"invalid_tool_input"`

                    - `"unavailable"`

                    - `"too_many_requests"`

                    - `"execution_time_exceeded"`

                  - `error_message: optional string or null`

                - `BetaToolSearchToolSearchResultBlockParam object`

                  - `type: "tool_search_tool_search_result"`

                  - `tool_references: array of BetaToolReferenceBlockParam`

                    - `type: "tool_reference"`

                    - `tool_name: string`

                      minLength: 1, maxLength: 256, pattern: ^[a-zA-Z0-9_-]{1,256}$

                    - `cache_control: optional BetaCacheControlEphemeral or null`

                      Create a cache control breakpoint at this content block.

              - `tool_use_id: string`

                pattern: ^srvtoolu_[a-zA-Z0-9_]+$

              - `cache_control: optional BetaCacheControlEphemeral or null`

                Create a cache control breakpoint at this content block.

            - `BetaMCPToolUseBlockParam object`

              - `type: "mcp_tool_use"`

              - `id: string`

                pattern: ^[a-zA-Z0-9_-]+$

              - `input: map[unknown]`

              - `name: string`

              - `server_name: string`

                The name of the MCP server

              - `cache_control: optional BetaCacheControlEphemeral or null`

                Create a cache control breakpoint at this content block.

            - `BetaRequestMCPToolResultBlockParam object`

              - `type: "mcp_tool_result"`

              - `tool_use_id: string`

                pattern: ^[a-zA-Z0-9_-]+$

              - `cache_control: optional BetaCacheControlEphemeral or null`

                Create a cache control breakpoint at this content block.

              - `content: optional string or array of BetaMCPToolResultContentParam`

                - `string`

                - `BetaMCPToolResultBlockParamContent = array of BetaMCPToolResultContentParam`

                  - `BetaTextBlockParam object`

                  - `BetaMCPToolResultImageBlockParam object`

                    An image from an MCP tool's result, sent back from an earlier response.

                    - `type: "image"`

                    - `source: BetaBase64ImageSource`

                      The image's media type and base64 data.

                      - `BetaBase64ImageSource object`

                    - `transformations: optional BetaImageTransformationsParam or null`

                      Configures the transformations the server applies to this image before the model observes it.

              - `is_error: optional boolean`

            - `BetaContainerUploadBlockParam object`

              A content block that represents a file to be uploaded to the container
              Files uploaded via this block will be available in the container's input directory.

              - `type: "container_upload"`

              - `file_id: string`

              - `cache_control: optional BetaCacheControlEphemeral or null`

                Create a cache control breakpoint at this content block.

            - `BetaCompactionBlockParam object`

              A compaction block containing summary of previous context.

              Users should round-trip these blocks from responses to subsequent requests
              to maintain context across compaction boundaries.

              When content is None, the block represents a failed compaction. The server
              treats these as no-ops. Empty string content is not allowed.

              - `type: "compaction"`

              - `cache_control: optional BetaCacheControlEphemeral or null`

                Create a cache control breakpoint at this content block.

              - `content: optional string or null`

                Summary of previously compacted content, or null if compaction failed

              - `encrypted_content: optional string or null`

                Opaque metadata from prior compaction, to be round-tripped verbatim

              - `signature: optional string or null`

                The block's signature as returned, to be sent back verbatim

              - `tool_changes: optional array of BetaRequestToolAdditionBlock or BetaRequestToolRemovalBlock or null`

                The tool changes of the compacted range, as the server returned them on this block: the `tool_addition` and `tool_removal` entries that take the request's `tools` to the tool set in effect at the end of the range. Send them back unchanged with the block.

                - `BetaRequestToolAdditionBlock object`

                  Mid-conversation directive to make a tool available.

                  `tool` is a reference to a tool (or MCP toolset) declared in the
                  request's `tools`. Under the `inline-tools-2026-09-15` beta it may
                  instead be a reference to a tool defined earlier in `messages`, or a
                  `tool_definition` object that carries an inline tool definition in
                  `definition` (the same object a `tools` entry holds). An `mcp_toolset`
                  definition also requires `mcp-client-2026-09-15` or a later MCP beta. The tool is
                  offered to the model from this point in the conversation onward.

                  - `type: "tool_addition"`

                  - `tool: BetaToolChangeToolReference or BetaToolChangeMCPToolReference or BetaToolChangeMCPToolsetReference or BetaToolChangeToolDefinitionParam`

                    - `BetaToolChangeToolReference object`

                      Reference to a single tool, by the name the model uses to call it: a
                      tool declared in `tools` or defined by an earlier `tool_addition`
                      block. Does not accept the composed `{server}_{name}` form the server
                      assigns to MCP-resolved tools; use `mcp_tool_reference` or
                      `mcp_toolset_reference` for those.

                      - `type: "tool_reference"`

                      - `name: string`

                        pattern: ^[a-zA-Z0-9_-]{1,128}$

                    - `BetaToolChangeMCPToolReference object`

                      Reference to a single MCP tool by its server and remote name; the
                      same `server_name`/`name` pair `mcp_tool_use` carries.

                      - `type: "mcp_tool_reference"`

                      - `name: string`

                      - `server_name: string`

                    - `BetaToolChangeMCPToolsetReference object`

                      Reference to every tool in the named MCP server's toolset.

                      - `type: "mcp_toolset_reference"`

                      - `server_name: string`

                    - `BetaToolChangeToolDefinitionParam object`

                      A tool defined by value: `definition` is a `tools` entry (any kind
                      `tools` accepts, an MCP toolset included). An `mcp_toolset` given here
                      also requires `mcp-client-2026-09-15` or a later MCP beta.

                      - `type: "tool_definition"`

                      - `definition: BetaToolUnion`

                        - `BetaTool object`

                          - `type: optional "custom" or null`

                          - `input_schema: object`

                            [JSON schema](https://json-schema.org/draft/2020-12) for this tool's input.

                            This defines the shape of the `input` that your tool accepts and that the model will produce.

                            - `type: "object"`

                            - `properties: optional map[unknown] or null`

                            - `required: optional array of string or null`

                          - `name: string`

                            Name of the tool.

                            This is how the tool will be called by the model and in `tool_use` blocks.

                            minLength: 1, maxLength: 128, pattern: ^[a-zA-Z0-9_-]{1,128}$

                          - `allowed_callers: optional array of "direct" or "code_execution_20250825" or "code_execution_20260120" or "code_execution_20260521"`

                            - `"direct"`

                            - `"code_execution_20250825"`

                            - `"code_execution_20260120"`

                            - `"code_execution_20260521"`

                          - `cache_control: optional BetaCacheControlEphemeral or null`

                            Create a cache control breakpoint at this content block.

                          - `defer_loading: optional boolean`

                            If true, tool will not be included in initial system prompt. Only loaded when returned via tool_reference from tool search.

                          - `description: optional string`

                            Description of what this tool does.

                            Tool descriptions should be as detailed as possible. The more information that the model has about what the tool is and how to use it, the better it will perform. You can use natural language descriptions to reinforce important aspects of the tool input JSON schema.

                          - `eager_input_streaming: optional boolean or null`

                            Enable eager input streaming for this tool. When true, tool input parameters will be streamed incrementally as they are generated, and types will be inferred on-the-fly rather than buffering the full JSON output. When false, streaming is disabled for this tool even if the fine-grained-tool-streaming beta is active. When null (default), uses the default behavior based on beta headers.

                          - `input_examples: optional array of map[unknown]`

                          - `strict: optional boolean`

                            When true, guarantees schema validation on tool names and inputs

                        - `BetaToolBash20241022 object`

                          - `type: "bash_20241022"`

                          - `name: "bash"`

                            Name of the tool.

                            This is how the tool will be called by the model and in `tool_use` blocks.

                          - `allowed_callers: optional array of "direct" or "code_execution_20250825" or "code_execution_20260120" or "code_execution_20260521"`

                            - `"direct"`

                            - `"code_execution_20250825"`

                            - `"code_execution_20260120"`

                            - `"code_execution_20260521"`

                          - `cache_control: optional BetaCacheControlEphemeral or null`

                            Create a cache control breakpoint at this content block.

                          - `defer_loading: optional boolean`

                            If true, tool will not be included in initial system prompt. Only loaded when returned via tool_reference from tool search.

                          - `input_examples: optional array of map[unknown]`

                          - `strict: optional boolean`

                            When true, guarantees schema validation on tool names and inputs

                        - `BetaToolBash20250124 object`

                          - `type: "bash_20250124"`

                          - `name: "bash"`

                            Name of the tool.

                            This is how the tool will be called by the model and in `tool_use` blocks.

                          - `allowed_callers: optional array of "direct" or "code_execution_20250825" or "code_execution_20260120" or "code_execution_20260521"`

                            - `"direct"`

                            - `"code_execution_20250825"`

                            - `"code_execution_20260120"`

                            - `"code_execution_20260521"`

                          - `cache_control: optional BetaCacheControlEphemeral or null`

                            Create a cache control breakpoint at this content block.

                          - `defer_loading: optional boolean`

                            If true, tool will not be included in initial system prompt. Only loaded when returned via tool_reference from tool search.

                          - `input_examples: optional array of map[unknown]`

                          - `strict: optional boolean`

                            When true, guarantees schema validation on tool names and inputs

                        - `BetaCodeExecutionTool20250522 object`

                          - `type: "code_execution_20250522"`

                          - `name: "code_execution"`

                            Name of the tool.

                            This is how the tool will be called by the model and in `tool_use` blocks.

                          - `allowed_callers: optional array of "direct" or "code_execution_20250825" or "code_execution_20260120" or "code_execution_20260521"`

                            - `"direct"`

                            - `"code_execution_20250825"`

                            - `"code_execution_20260120"`

                            - `"code_execution_20260521"`

                          - `cache_control: optional BetaCacheControlEphemeral or null`

                            Create a cache control breakpoint at this content block.

                          - `defer_loading: optional boolean`

                            If true, tool will not be included in initial system prompt. Only loaded when returned via tool_reference from tool search.

                          - `strict: optional boolean`

                            When true, guarantees schema validation on tool names and inputs

                        - `BetaCodeExecutionTool20250825 object`

                          - `type: "code_execution_20250825"`

                          - `name: "code_execution"`

                            Name of the tool.

                            This is how the tool will be called by the model and in `tool_use` blocks.

                          - `allowed_callers: optional array of "direct" or "code_execution_20250825" or "code_execution_20260120" or "code_execution_20260521"`

                            - `"direct"`

                            - `"code_execution_20250825"`

                            - `"code_execution_20260120"`

                            - `"code_execution_20260521"`

                          - `cache_control: optional BetaCacheControlEphemeral or null`

                            Create a cache control breakpoint at this content block.

                          - `defer_loading: optional boolean`

                            If true, tool will not be included in initial system prompt. Only loaded when returned via tool_reference from tool search.

                          - `strict: optional boolean`

                            When true, guarantees schema validation on tool names and inputs

                        - `BetaCodeExecutionTool20260120 object`

                          A `tools` entry for the code execution tool, version `code_execution_20260120`. It adds REPL state persistence to version `code_execution_20250825`.

                          REPL state persistence applies with programmatic tool calling. With it, the Python interpreter state, such as variable bindings, persists across requests that reuse the container.

                          See the [code execution tool guide](https://platform.claude.com/docs/en/agents-and-tools/tool-use/code-execution-tool?sdk=http#tool-versions) to learn what each tool version adds.

                          - `type: "code_execution_20260120"`

                          - `name: "code_execution"`

                            Name of the tool.

                            This is how the tool will be called by the model and in `tool_use` blocks.

                          - `allowed_callers: optional array of "direct" or "code_execution_20250825" or "code_execution_20260120" or "code_execution_20260521"`

                            - `"direct"`

                            - `"code_execution_20250825"`

                            - `"code_execution_20260120"`

                            - `"code_execution_20260521"`

                          - `cache_control: optional BetaCacheControlEphemeral or null`

                            Create a cache control breakpoint at this content block.

                          - `defer_loading: optional boolean`

                            If true, tool will not be included in initial system prompt. Only loaded when returned via tool_reference from tool search.

                          - `strict: optional boolean`

                            When true, guarantees schema validation on tool names and inputs

                        - `BetaCodeExecutionTool20260521 object`

                          Code execution tool with REPL state persistence.

                          - `type: "code_execution_20260521"`

                          - `name: "code_execution"`

                            Name of the tool.

                            This is how the tool will be called by the model and in `tool_use` blocks.

                          - `allowed_callers: optional array of "direct" or "code_execution_20250825" or "code_execution_20260120" or "code_execution_20260521"`

                            - `"direct"`

                            - `"code_execution_20250825"`

                            - `"code_execution_20260120"`

                            - `"code_execution_20260521"`

                          - `cache_control: optional BetaCacheControlEphemeral or null`

                            Create a cache control breakpoint at this content block.

                          - `defer_loading: optional boolean`

                            If true, tool will not be included in initial system prompt. Only loaded when returned via tool_reference from tool search.

                          - `strict: optional boolean`

                            When true, guarantees schema validation on tool names and inputs

                        - `BetaBrowserToolset20260801 object`

                          The browser toolset: a single `tools[]` entry (carrying no
                          `name`) that declares the browser tool family. The model is served
                          the family's tool with any members disabled via `configs` removed
                          from its schema.

                          - `type: "browser_toolset_20260801"`

                          - `cache_control: optional BetaCacheControlEphemeral or null`

                            Create a cache control breakpoint at this content block.

                          - `configs: optional BetaBrowserToolsetConfigs or null`

                            Sparse per-member overrides, keyed by member name. Absent, null, and {} are equivalent; a member's defaults apply wherever its key is absent.

                            - `type: optional BetaBrowserTypeConfig or null`

                              `type`'s config overrides.

                              - `defer_loading: optional boolean or null`

                                Defer loading for this member. Must resolve to the same value on every enabled member of the toolset.

                              - `enabled: optional boolean or null`

                                Whether this member is offered to the model. Default is per member, per the toolset's documentation. A member whose enabled resolves false is withheld from the served schema.

                            - `close_tab: optional BetaBrowserCloseTabConfig or null`

                              `close_tab`'s config overrides.

                              - `defer_loading: optional boolean or null`

                                Defer loading for this member. Must resolve to the same value on every enabled member of the toolset.

                              - `enabled: optional boolean or null`

                                Whether this member is offered to the model. Default is per member, per the toolset's documentation. A member whose enabled resolves false is withheld from the served schema.

                            - `double_click: optional BetaBrowserDoubleClickConfig or null`

                              `double_click`'s config overrides.

                              - `defer_loading: optional boolean or null`

                                Defer loading for this member. Must resolve to the same value on every enabled member of the toolset.

                              - `enabled: optional boolean or null`

                                Whether this member is offered to the model. Default is per member, per the toolset's documentation. A member whose enabled resolves false is withheld from the served schema.

                            - `file_upload: optional BetaBrowserFileUploadConfig or null`

                              `file_upload`'s config overrides.

                              - `defer_loading: optional boolean or null`

                                Defer loading for this member. Must resolve to the same value on every enabled member of the toolset.

                              - `enabled: optional boolean or null`

                                Whether this member is offered to the model. Default is per member, per the toolset's documentation. A member whose enabled resolves false is withheld from the served schema.

                            - `find: optional BetaBrowserFindConfig or null`

                              `find`'s config overrides.

                              - `defer_loading: optional boolean or null`

                                Defer loading for this member. Must resolve to the same value on every enabled member of the toolset.

                              - `enabled: optional boolean or null`

                                Whether this member is offered to the model. Default is per member, per the toolset's documentation. A member whose enabled resolves false is withheld from the served schema.

                            - `form_input: optional BetaBrowserFormInputConfig or null`

                              `form_input`'s config overrides.

                              - `defer_loading: optional boolean or null`

                                Defer loading for this member. Must resolve to the same value on every enabled member of the toolset.

                              - `enabled: optional boolean or null`

                                Whether this member is offered to the model. Default is per member, per the toolset's documentation. A member whose enabled resolves false is withheld from the served schema.

                            - `get_page_text: optional BetaBrowserGetPageTextConfig or null`

                              `get_page_text`'s config overrides.

                              - `defer_loading: optional boolean or null`

                                Defer loading for this member. Must resolve to the same value on every enabled member of the toolset.

                              - `enabled: optional boolean or null`

                                Whether this member is offered to the model. Default is per member, per the toolset's documentation. A member whose enabled resolves false is withheld from the served schema.

                            - `hold_key: optional BetaBrowserHoldKeyConfig or null`

                              `hold_key`'s config overrides.

                              - `defer_loading: optional boolean or null`

                                Defer loading for this member. Must resolve to the same value on every enabled member of the toolset.

                              - `enabled: optional boolean or null`

                                Whether this member is offered to the model. Default is per member, per the toolset's documentation. A member whose enabled resolves false is withheld from the served schema.

                            - `hover: optional BetaBrowserHoverConfig or null`

                              `hover`'s config overrides.

                              - `defer_loading: optional boolean or null`

                                Defer loading for this member. Must resolve to the same value on every enabled member of the toolset.

                              - `enabled: optional boolean or null`

                                Whether this member is offered to the model. Default is per member, per the toolset's documentation. A member whose enabled resolves false is withheld from the served schema.

                            - `javascript_exec: optional BetaBrowserJavaScriptExecConfig or null`

                              `javascript_exec`'s config overrides.

                              - `defer_loading: optional boolean or null`

                                Defer loading for this member. Must resolve to the same value on every enabled member of the toolset.

                              - `enabled: optional boolean or null`

                                Whether this member is offered to the model. Default is per member, per the toolset's documentation. A member whose enabled resolves false is withheld from the served schema.

                            - `key: optional BetaBrowserKeyConfig or null`

                              `key`'s config overrides.

                              - `defer_loading: optional boolean or null`

                                Defer loading for this member. Must resolve to the same value on every enabled member of the toolset.

                              - `enabled: optional boolean or null`

                                Whether this member is offered to the model. Default is per member, per the toolset's documentation. A member whose enabled resolves false is withheld from the served schema.

                            - `left_click: optional BetaBrowserLeftClickConfig or null`

                              `left_click`'s config overrides.

                              - `defer_loading: optional boolean or null`

                                Defer loading for this member. Must resolve to the same value on every enabled member of the toolset.

                              - `enabled: optional boolean or null`

                                Whether this member is offered to the model. Default is per member, per the toolset's documentation. A member whose enabled resolves false is withheld from the served schema.

                            - `left_click_drag: optional BetaBrowserLeftClickDragConfig or null`

                              `left_click_drag`'s config overrides.

                              - `defer_loading: optional boolean or null`

                                Defer loading for this member. Must resolve to the same value on every enabled member of the toolset.

                              - `enabled: optional boolean or null`

                                Whether this member is offered to the model. Default is per member, per the toolset's documentation. A member whose enabled resolves false is withheld from the served schema.

                            - `left_mouse_down: optional BetaBrowserLeftMouseDownConfig or null`

                              `left_mouse_down`'s config overrides.

                              - `defer_loading: optional boolean or null`

                                Defer loading for this member. Must resolve to the same value on every enabled member of the toolset.

                              - `enabled: optional boolean or null`

                                Whether this member is offered to the model. Default is per member, per the toolset's documentation. A member whose enabled resolves false is withheld from the served schema.

                            - `left_mouse_up: optional BetaBrowserLeftMouseUpConfig or null`

                              `left_mouse_up`'s config overrides.

                              - `defer_loading: optional boolean or null`

                                Defer loading for this member. Must resolve to the same value on every enabled member of the toolset.

                              - `enabled: optional boolean or null`

                                Whether this member is offered to the model. Default is per member, per the toolset's documentation. A member whose enabled resolves false is withheld from the served schema.

                            - `list_tabs: optional BetaBrowserListTabsConfig or null`

                              `list_tabs`'s config overrides.

                              - `defer_loading: optional boolean or null`

                                Defer loading for this member. Must resolve to the same value on every enabled member of the toolset.

                              - `enabled: optional boolean or null`

                                Whether this member is offered to the model. Default is per member, per the toolset's documentation. A member whose enabled resolves false is withheld from the served schema.

                            - `middle_click: optional BetaBrowserMiddleClickConfig or null`

                              `middle_click`'s config overrides.

                              - `defer_loading: optional boolean or null`

                                Defer loading for this member. Must resolve to the same value on every enabled member of the toolset.

                              - `enabled: optional boolean or null`

                                Whether this member is offered to the model. Default is per member, per the toolset's documentation. A member whose enabled resolves false is withheld from the served schema.

                            - `mouse_move: optional BetaBrowserMouseMoveConfig or null`

                              `mouse_move`'s config overrides.

                              - `defer_loading: optional boolean or null`

                                Defer loading for this member. Must resolve to the same value on every enabled member of the toolset.

                              - `enabled: optional boolean or null`

                                Whether this member is offered to the model. Default is per member, per the toolset's documentation. A member whose enabled resolves false is withheld from the served schema.

                            - `navigate: optional BetaBrowserNavigateConfig or null`

                              `navigate`'s config overrides.

                              - `defer_loading: optional boolean or null`

                                Defer loading for this member. Must resolve to the same value on every enabled member of the toolset.

                              - `enabled: optional boolean or null`

                                Whether this member is offered to the model. Default is per member, per the toolset's documentation. A member whose enabled resolves false is withheld from the served schema.

                            - `new_tab: optional BetaBrowserNewTabConfig or null`

                              `new_tab`'s config overrides.

                              - `defer_loading: optional boolean or null`

                                Defer loading for this member. Must resolve to the same value on every enabled member of the toolset.

                              - `enabled: optional boolean or null`

                                Whether this member is offered to the model. Default is per member, per the toolset's documentation. A member whose enabled resolves false is withheld from the served schema.

                            - `read_console: optional BetaBrowserReadConsoleConfig or null`

                              `read_console`'s config overrides.

                              - `defer_loading: optional boolean or null`

                                Defer loading for this member. Must resolve to the same value on every enabled member of the toolset.

                              - `enabled: optional boolean or null`

                                Whether this member is offered to the model. Default is per member, per the toolset's documentation. A member whose enabled resolves false is withheld from the served schema.

                            - `read_network: optional BetaBrowserReadNetworkConfig or null`

                              `read_network`'s config overrides.

                              - `defer_loading: optional boolean or null`

                                Defer loading for this member. Must resolve to the same value on every enabled member of the toolset.

                              - `enabled: optional boolean or null`

                                Whether this member is offered to the model. Default is per member, per the toolset's documentation. A member whose enabled resolves false is withheld from the served schema.

                            - `read_page: optional BetaBrowserReadPageConfig or null`

                              `read_page`'s config overrides.

                              - `defer_loading: optional boolean or null`

                                Defer loading for this member. Must resolve to the same value on every enabled member of the toolset.

                              - `enabled: optional boolean or null`

                                Whether this member is offered to the model. Default is per member, per the toolset's documentation. A member whose enabled resolves false is withheld from the served schema.

                            - `right_click: optional BetaBrowserRightClickConfig or null`

                              `right_click`'s config overrides.

                              - `defer_loading: optional boolean or null`

                                Defer loading for this member. Must resolve to the same value on every enabled member of the toolset.

                              - `enabled: optional boolean or null`

                                Whether this member is offered to the model. Default is per member, per the toolset's documentation. A member whose enabled resolves false is withheld from the served schema.

                            - `screenshot: optional BetaBrowserScreenshotConfig or null`

                              `screenshot`'s config overrides.

                              - `defer_loading: optional boolean or null`

                                Defer loading for this member. Must resolve to the same value on every enabled member of the toolset.

                              - `enabled: optional boolean or null`

                                Whether this member is offered to the model. Default is per member, per the toolset's documentation. A member whose enabled resolves false is withheld from the served schema.

                            - `scroll: optional BetaBrowserScrollConfig or null`

                              `scroll`'s config overrides.

                              - `defer_loading: optional boolean or null`

                                Defer loading for this member. Must resolve to the same value on every enabled member of the toolset.

                              - `enabled: optional boolean or null`

                                Whether this member is offered to the model. Default is per member, per the toolset's documentation. A member whose enabled resolves false is withheld from the served schema.

                            - `scroll_to: optional BetaBrowserScrollToConfig or null`

                              `scroll_to`'s config overrides.

                              - `defer_loading: optional boolean or null`

                                Defer loading for this member. Must resolve to the same value on every enabled member of the toolset.

                              - `enabled: optional boolean or null`

                                Whether this member is offered to the model. Default is per member, per the toolset's documentation. A member whose enabled resolves false is withheld from the served schema.

                            - `switch_tab: optional BetaBrowserSwitchTabConfig or null`

                              `switch_tab`'s config overrides.

                              - `defer_loading: optional boolean or null`

                                Defer loading for this member. Must resolve to the same value on every enabled member of the toolset.

                              - `enabled: optional boolean or null`

                                Whether this member is offered to the model. Default is per member, per the toolset's documentation. A member whose enabled resolves false is withheld from the served schema.

                            - `triple_click: optional BetaBrowserTripleClickConfig or null`

                              `triple_click`'s config overrides.

                              - `defer_loading: optional boolean or null`

                                Defer loading for this member. Must resolve to the same value on every enabled member of the toolset.

                              - `enabled: optional boolean or null`

                                Whether this member is offered to the model. Default is per member, per the toolset's documentation. A member whose enabled resolves false is withheld from the served schema.

                            - `wait: optional BetaBrowserWaitConfig or null`

                              `wait`'s config overrides.

                              - `defer_loading: optional boolean or null`

                                Defer loading for this member. Must resolve to the same value on every enabled member of the toolset.

                              - `enabled: optional boolean or null`

                                Whether this member is offered to the model. Default is per member, per the toolset's documentation. A member whose enabled resolves false is withheld from the served schema.

                            - `zoom: optional BetaBrowserZoomConfig or null`

                              `zoom`'s config overrides.

                              - `defer_loading: optional boolean or null`

                                Defer loading for this member. Must resolve to the same value on every enabled member of the toolset.

                              - `enabled: optional boolean or null`

                                Whether this member is offered to the model. Default is per member, per the toolset's documentation. A member whose enabled resolves false is withheld from the served schema.

                        - `BetaToolComputerUse20241022 object`

                          - `type: "computer_20241022"`

                          - `display_height_px: number`

                            The height of the display in pixels.

                            minimum: 1

                          - `display_width_px: number`

                            The width of the display in pixels.

                            minimum: 1

                          - `name: "computer"`

                            Name of the tool.

                            This is how the tool will be called by the model and in `tool_use` blocks.

                          - `allowed_callers: optional array of "direct" or "code_execution_20250825" or "code_execution_20260120" or "code_execution_20260521"`

                            - `"direct"`

                            - `"code_execution_20250825"`

                            - `"code_execution_20260120"`

                            - `"code_execution_20260521"`

                          - `cache_control: optional BetaCacheControlEphemeral or null`

                            Create a cache control breakpoint at this content block.

                          - `defer_loading: optional boolean`

                            If true, tool will not be included in initial system prompt. Only loaded when returned via tool_reference from tool search.

                          - `display_number: optional number or null`

                            The X11 display number (e.g. 0, 1) for the display.

                            minimum: 0

                          - `input_examples: optional array of map[unknown]`

                          - `strict: optional boolean`

                            When true, guarantees schema validation on tool names and inputs

                        - `BetaMemoryTool20250818 object`

                          - `type: "memory_20250818"`

                          - `name: "memory"`

                            Name of the tool.

                            This is how the tool will be called by the model and in `tool_use` blocks.

                          - `allowed_callers: optional array of "direct" or "code_execution_20250825" or "code_execution_20260120" or "code_execution_20260521"`

                            - `"direct"`

                            - `"code_execution_20250825"`

                            - `"code_execution_20260120"`

                            - `"code_execution_20260521"`

                          - `cache_control: optional BetaCacheControlEphemeral or null`

                            Create a cache control breakpoint at this content block.

                          - `defer_loading: optional boolean`

                            If true, tool will not be included in initial system prompt. Only loaded when returned via tool_reference from tool search.

                          - `input_examples: optional array of map[unknown]`

                          - `strict: optional boolean`

                            When true, guarantees schema validation on tool names and inputs

                        - `BetaToolComputerUse20250124 object`

                          - `type: "computer_20250124"`

                          - `display_height_px: number`

                            The height of the display in pixels.

                            minimum: 1

                          - `display_width_px: number`

                            The width of the display in pixels.

                            minimum: 1

                          - `name: "computer"`

                            Name of the tool.

                            This is how the tool will be called by the model and in `tool_use` blocks.

                          - `allowed_callers: optional array of "direct" or "code_execution_20250825" or "code_execution_20260120" or "code_execution_20260521"`

                            - `"direct"`

                            - `"code_execution_20250825"`

                            - `"code_execution_20260120"`

                            - `"code_execution_20260521"`

                          - `cache_control: optional BetaCacheControlEphemeral or null`

                            Create a cache control breakpoint at this content block.

                          - `defer_loading: optional boolean`

                            If true, tool will not be included in initial system prompt. Only loaded when returned via tool_reference from tool search.

                          - `display_number: optional number or null`

                            The X11 display number (e.g. 0, 1) for the display.

                            minimum: 0

                          - `input_examples: optional array of map[unknown]`

                          - `strict: optional boolean`

                            When true, guarantees schema validation on tool names and inputs

                        - `BetaToolTextEditor20241022 object`

                          - `type: "text_editor_20241022"`

                          - `name: "str_replace_editor"`

                            Name of the tool.

                            This is how the tool will be called by the model and in `tool_use` blocks.

                          - `allowed_callers: optional array of "direct" or "code_execution_20250825" or "code_execution_20260120" or "code_execution_20260521"`

                            - `"direct"`

                            - `"code_execution_20250825"`

                            - `"code_execution_20260120"`

                            - `"code_execution_20260521"`

                          - `cache_control: optional BetaCacheControlEphemeral or null`

                            Create a cache control breakpoint at this content block.

                          - `defer_loading: optional boolean`

                            If true, tool will not be included in initial system prompt. Only loaded when returned via tool_reference from tool search.

                          - `input_examples: optional array of map[unknown]`

                          - `strict: optional boolean`

                            When true, guarantees schema validation on tool names and inputs

                        - `BetaToolComputerUse20251124 object`

                          - `type: "computer_20251124"`

                          - `display_height_px: number`

                            The height of the display in pixels.

                            minimum: 1

                          - `display_width_px: number`

                            The width of the display in pixels.

                            minimum: 1

                          - `name: "computer"`

                            Name of the tool.

                            This is how the tool will be called by the model and in `tool_use` blocks.

                          - `allowed_callers: optional array of "direct" or "code_execution_20250825" or "code_execution_20260120" or "code_execution_20260521"`

                            - `"direct"`

                            - `"code_execution_20250825"`

                            - `"code_execution_20260120"`

                            - `"code_execution_20260521"`

                          - `cache_control: optional BetaCacheControlEphemeral or null`

                            Create a cache control breakpoint at this content block.

                          - `defer_loading: optional boolean`

                            If true, tool will not be included in initial system prompt. Only loaded when returned via tool_reference from tool search.

                          - `display_number: optional number or null`

                            The X11 display number (e.g. 0, 1) for the display.

                            minimum: 0

                          - `enable_zoom: optional boolean`

                            Whether to enable an action to take a zoomed-in screenshot of the screen.

                          - `input_examples: optional array of map[unknown]`

                          - `strict: optional boolean`

                            When true, guarantees schema validation on tool names and inputs

                        - `BetaComputerToolset20260801 object`

                          The computer toolset: a single `tools[]` entry (carrying no
                          `name`) that declares the computer tool family. The model is
                          served the family's tool with any members disabled via `configs`
                          removed from its schema. Every member is enabled by default, zoom
                          included. The single-tool options `display_number` and
                          `enable_zoom` are not fields of a toolset entry — it carries only
                          `type`, `configs`, and `cache_control`; zoom is controlled
                          via `configs.zoom.enabled`.

                          - `type: "computer_toolset_20260801"`

                          - `cache_control: optional BetaCacheControlEphemeral or null`

                            Create a cache control breakpoint at this content block.

                          - `configs: optional BetaComputerToolsetConfigs or null`

                            Sparse per-member overrides, keyed by member name. Absent, null, and {} are equivalent; a member's defaults apply wherever its key is absent.

                            - `type: optional BetaComputerTypeConfig or null`

                              `type`'s config overrides.

                              - `defer_loading: optional boolean or null`

                                Defer loading for this member. Must resolve to the same value on every enabled member of the toolset.

                              - `enabled: optional boolean or null`

                                Whether this member is offered to the model. Default is per member, per the toolset's documentation. A member whose enabled resolves false is withheld from the served schema.

                            - `cursor_position: optional BetaComputerCursorPositionConfig or null`

                              `cursor_position`'s config overrides.

                              - `defer_loading: optional boolean or null`

                                Defer loading for this member. Must resolve to the same value on every enabled member of the toolset.

                              - `enabled: optional boolean or null`

                                Whether this member is offered to the model. Default is per member, per the toolset's documentation. A member whose enabled resolves false is withheld from the served schema.

                            - `double_click: optional BetaComputerDoubleClickConfig or null`

                              `double_click`'s config overrides.

                              - `defer_loading: optional boolean or null`

                                Defer loading for this member. Must resolve to the same value on every enabled member of the toolset.

                              - `enabled: optional boolean or null`

                                Whether this member is offered to the model. Default is per member, per the toolset's documentation. A member whose enabled resolves false is withheld from the served schema.

                            - `hold_key: optional BetaComputerHoldKeyConfig or null`

                              `hold_key`'s config overrides.

                              - `defer_loading: optional boolean or null`

                                Defer loading for this member. Must resolve to the same value on every enabled member of the toolset.

                              - `enabled: optional boolean or null`

                                Whether this member is offered to the model. Default is per member, per the toolset's documentation. A member whose enabled resolves false is withheld from the served schema.

                            - `key: optional BetaComputerKeyConfig or null`

                              `key`'s config overrides.

                              - `defer_loading: optional boolean or null`

                                Defer loading for this member. Must resolve to the same value on every enabled member of the toolset.

                              - `enabled: optional boolean or null`

                                Whether this member is offered to the model. Default is per member, per the toolset's documentation. A member whose enabled resolves false is withheld from the served schema.

                            - `left_click: optional BetaComputerLeftClickConfig or null`

                              `left_click`'s config overrides.

                              - `defer_loading: optional boolean or null`

                                Defer loading for this member. Must resolve to the same value on every enabled member of the toolset.

                              - `enabled: optional boolean or null`

                                Whether this member is offered to the model. Default is per member, per the toolset's documentation. A member whose enabled resolves false is withheld from the served schema.

                            - `left_click_drag: optional BetaComputerLeftClickDragConfig or null`

                              `left_click_drag`'s config overrides.

                              - `defer_loading: optional boolean or null`

                                Defer loading for this member. Must resolve to the same value on every enabled member of the toolset.

                              - `enabled: optional boolean or null`

                                Whether this member is offered to the model. Default is per member, per the toolset's documentation. A member whose enabled resolves false is withheld from the served schema.

                            - `left_mouse_down: optional BetaComputerLeftMouseDownConfig or null`

                              `left_mouse_down`'s config overrides.

                              - `defer_loading: optional boolean or null`

                                Defer loading for this member. Must resolve to the same value on every enabled member of the toolset.

                              - `enabled: optional boolean or null`

                                Whether this member is offered to the model. Default is per member, per the toolset's documentation. A member whose enabled resolves false is withheld from the served schema.

                            - `left_mouse_up: optional BetaComputerLeftMouseUpConfig or null`

                              `left_mouse_up`'s config overrides.

                              - `defer_loading: optional boolean or null`

                                Defer loading for this member. Must resolve to the same value on every enabled member of the toolset.

                              - `enabled: optional boolean or null`

                                Whether this member is offered to the model. Default is per member, per the toolset's documentation. A member whose enabled resolves false is withheld from the served schema.

                            - `middle_click: optional BetaComputerMiddleClickConfig or null`

                              `middle_click`'s config overrides.

                              - `defer_loading: optional boolean or null`

                                Defer loading for this member. Must resolve to the same value on every enabled member of the toolset.

                              - `enabled: optional boolean or null`

                                Whether this member is offered to the model. Default is per member, per the toolset's documentation. A member whose enabled resolves false is withheld from the served schema.

                            - `mouse_move: optional BetaComputerMouseMoveConfig or null`

                              `mouse_move`'s config overrides.

                              - `defer_loading: optional boolean or null`

                                Defer loading for this member. Must resolve to the same value on every enabled member of the toolset.

                              - `enabled: optional boolean or null`

                                Whether this member is offered to the model. Default is per member, per the toolset's documentation. A member whose enabled resolves false is withheld from the served schema.

                            - `right_click: optional BetaComputerRightClickConfig or null`

                              `right_click`'s config overrides.

                              - `defer_loading: optional boolean or null`

                                Defer loading for this member. Must resolve to the same value on every enabled member of the toolset.

                              - `enabled: optional boolean or null`

                                Whether this member is offered to the model. Default is per member, per the toolset's documentation. A member whose enabled resolves false is withheld from the served schema.

                            - `screenshot: optional BetaComputerScreenshotConfig or null`

                              `screenshot`'s config overrides.

                              - `defer_loading: optional boolean or null`

                                Defer loading for this member. Must resolve to the same value on every enabled member of the toolset.

                              - `enabled: optional boolean or null`

                                Whether this member is offered to the model. Default is per member, per the toolset's documentation. A member whose enabled resolves false is withheld from the served schema.

                            - `scroll: optional BetaComputerScrollConfig or null`

                              `scroll`'s config overrides.

                              - `defer_loading: optional boolean or null`

                                Defer loading for this member. Must resolve to the same value on every enabled member of the toolset.

                              - `enabled: optional boolean or null`

                                Whether this member is offered to the model. Default is per member, per the toolset's documentation. A member whose enabled resolves false is withheld from the served schema.

                            - `triple_click: optional BetaComputerTripleClickConfig or null`

                              `triple_click`'s config overrides.

                              - `defer_loading: optional boolean or null`

                                Defer loading for this member. Must resolve to the same value on every enabled member of the toolset.

                              - `enabled: optional boolean or null`

                                Whether this member is offered to the model. Default is per member, per the toolset's documentation. A member whose enabled resolves false is withheld from the served schema.

                            - `wait: optional BetaComputerWaitConfig or null`

                              `wait`'s config overrides.

                              - `defer_loading: optional boolean or null`

                                Defer loading for this member. Must resolve to the same value on every enabled member of the toolset.

                              - `enabled: optional boolean or null`

                                Whether this member is offered to the model. Default is per member, per the toolset's documentation. A member whose enabled resolves false is withheld from the served schema.

                            - `zoom: optional BetaComputerZoomConfig or null`

                              `zoom`'s config overrides.

                              - `defer_loading: optional boolean or null`

                                Defer loading for this member. Must resolve to the same value on every enabled member of the toolset.

                              - `enabled: optional boolean or null`

                                Whether this member is offered to the model. Default is per member, per the toolset's documentation. A member whose enabled resolves false is withheld from the served schema.

                        - `BetaToolTextEditor20250124 object`

                          - `type: "text_editor_20250124"`

                          - `name: "str_replace_editor"`

                            Name of the tool.

                            This is how the tool will be called by the model and in `tool_use` blocks.

                          - `allowed_callers: optional array of "direct" or "code_execution_20250825" or "code_execution_20260120" or "code_execution_20260521"`

                            - `"direct"`

                            - `"code_execution_20250825"`

                            - `"code_execution_20260120"`

                            - `"code_execution_20260521"`

                          - `cache_control: optional BetaCacheControlEphemeral or null`

                            Create a cache control breakpoint at this content block.

                          - `defer_loading: optional boolean`

                            If true, tool will not be included in initial system prompt. Only loaded when returned via tool_reference from tool search.

                          - `input_examples: optional array of map[unknown]`

                          - `strict: optional boolean`

                            When true, guarantees schema validation on tool names and inputs

                        - `BetaToolTextEditor20250429 object`

                          - `type: "text_editor_20250429"`

                          - `name: "str_replace_based_edit_tool"`

                            Name of the tool.

                            This is how the tool will be called by the model and in `tool_use` blocks.

                          - `allowed_callers: optional array of "direct" or "code_execution_20250825" or "code_execution_20260120" or "code_execution_20260521"`

                            - `"direct"`

                            - `"code_execution_20250825"`

                            - `"code_execution_20260120"`

                            - `"code_execution_20260521"`

                          - `cache_control: optional BetaCacheControlEphemeral or null`

                            Create a cache control breakpoint at this content block.

                          - `defer_loading: optional boolean`

                            If true, tool will not be included in initial system prompt. Only loaded when returned via tool_reference from tool search.

                          - `input_examples: optional array of map[unknown]`

                          - `strict: optional boolean`

                            When true, guarantees schema validation on tool names and inputs

                        - `BetaToolTextEditor20250728 object`

                          - `type: "text_editor_20250728"`

                          - `name: "str_replace_based_edit_tool"`

                            Name of the tool.

                            This is how the tool will be called by the model and in `tool_use` blocks.

                          - `allowed_callers: optional array of "direct" or "code_execution_20250825" or "code_execution_20260120" or "code_execution_20260521"`

                            - `"direct"`

                            - `"code_execution_20250825"`

                            - `"code_execution_20260120"`

                            - `"code_execution_20260521"`

                          - `cache_control: optional BetaCacheControlEphemeral or null`

                            Create a cache control breakpoint at this content block.

                          - `defer_loading: optional boolean`

                            If true, tool will not be included in initial system prompt. Only loaded when returned via tool_reference from tool search.

                          - `input_examples: optional array of map[unknown]`

                          - `max_characters: optional number or null`

                            Maximum number of characters to display when viewing a file. If not specified, defaults to displaying the full file.

                            minimum: 1

                          - `strict: optional boolean`

                            When true, guarantees schema validation on tool names and inputs

                        - `BetaWebSearchTool20250305 object`

                          - `type: "web_search_20250305"`

                          - `name: "web_search"`

                            Name of the tool.

                            This is how the tool will be called by the model and in `tool_use` blocks.

                          - `allowed_callers: optional array of "direct" or "code_execution_20250825" or "code_execution_20260120" or "code_execution_20260521"`

                            - `"direct"`

                            - `"code_execution_20250825"`

                            - `"code_execution_20260120"`

                            - `"code_execution_20260521"`

                          - `allowed_domains: optional array of string or null`

                            If provided, only these domains will be included in results. Cannot be used alongside `blocked_domains`.

                          - `blocked_domains: optional array of string or null`

                            If provided, these domains will never appear in results. Cannot be used alongside `allowed_domains`.

                          - `cache_control: optional BetaCacheControlEphemeral or null`

                            Create a cache control breakpoint at this content block.

                          - `defer_loading: optional boolean`

                            If true, tool will not be included in initial system prompt. Only loaded when returned via tool_reference from tool search.

                          - `max_uses: optional number or null`

                            Maximum number of times the tool can be used in the API request.

                            minimum: 1

                          - `strict: optional boolean`

                            When true, guarantees schema validation on tool names and inputs

                          - `user_location: optional BetaUserLocation or null`

                            Parameters for the user's location. Used to provide more relevant search results.

                            - `type: "approximate"`

                            - `city: optional string or null`

                              The city of the user.

                              minLength: 1, maxLength: 255

                            - `country: optional string or null`

                              The two letter [ISO country code](https://en.wikipedia.org/wiki/ISO_3166-1_alpha-2) of the user.

                              minLength: 2, maxLength: 2

                            - `region: optional string or null`

                              The region of the user.

                              minLength: 1, maxLength: 255

                            - `timezone: optional string or null`

                              The [IANA timezone](https://nodatime.org/TimeZones) of the user.

                              minLength: 1, maxLength: 255

                        - `BetaWebFetchTool20250910 object`

                          - `type: "web_fetch_20250910"`

                          - `name: "web_fetch"`

                            Name of the tool.

                            This is how the tool will be called by the model and in `tool_use` blocks.

                          - `allowed_callers: optional array of "direct" or "code_execution_20250825" or "code_execution_20260120" or "code_execution_20260521"`

                            - `"direct"`

                            - `"code_execution_20250825"`

                            - `"code_execution_20260120"`

                            - `"code_execution_20260521"`

                          - `allowed_domains: optional array of string or null`

                            List of domains to allow fetching from

                          - `blocked_domains: optional array of string or null`

                            List of domains to block fetching from

                          - `cache_control: optional BetaCacheControlEphemeral or null`

                            Create a cache control breakpoint at this content block.

                          - `citations: optional BetaCitationsConfigParam or null`

                            Citations configuration for fetched documents. Citations are disabled by default.

                          - `defer_loading: optional boolean`

                            If true, tool will not be included in initial system prompt. Only loaded when returned via tool_reference from tool search.

                          - `max_content_tokens: optional number or null`

                            Maximum number of tokens used by including web page text content in the context. The limit is approximate and does not apply to binary content such as PDFs.

                            minimum: 1

                          - `max_uses: optional number or null`

                            Maximum number of times the tool can be used in the API request.

                            minimum: 1

                          - `strict: optional boolean`

                            When true, guarantees schema validation on tool names and inputs

                          - `url_sources: optional BetaWebFetchURLSources or null`

                            Which sources contribute to the set of URLs the tool may fetch. Omitted means every source.

                            - `client_tool_results: optional BetaWebFetchURLSourceAll or BetaWebFetchURLSourceNone or BetaWebFetchURLSourceOnly or BetaWebFetchURLSourceExcept`

                              Which client tools' results contribute fetchable URLs: "all", "none", or an only or except list of client tool names from tools[].

                              - `BetaWebFetchURLSourceAll object`

                                The `url_sources` variant under which a source contributes in
                                full: every result of the tool filter's source, or all user input.

                                - `type: "all"`

                              - `BetaWebFetchURLSourceNone object`

                                The `url_sources` variant under which a source contributes nothing:
                                no result of the tool filter's source, or no user input.

                                - `type: "none"`

                              - `BetaWebFetchURLSourceOnly object`

                                The tool filter variant under which only the named tools' results
                                contribute.

                                - `type: "only"`

                                - `tools: array of BetaWebFetchURLSourceToolReference`

                                  - `type: "tool_reference"`

                                  - `name: string`

                              - `BetaWebFetchURLSourceExcept object`

                                The tool filter variant under which every result but the named
                                tools' contributes.

                                - `type: "except"`

                                - `tools: array of BetaWebFetchURLSourceToolReference`

                                  - `type: "tool_reference"`

                                  - `name: string`

                            - `server_tool_results: optional BetaWebFetchURLSourceAll or BetaWebFetchURLSourceNone or BetaWebFetchURLSourceOnly or BetaWebFetchURLSourceExcept`

                              Which server tools' results contribute fetchable URLs: "all", "none", or an only or except list of server tool names from tools[]; only web_search and web_fetch results ever contribute.

                              - `BetaWebFetchURLSourceAll object`

                                The `url_sources` variant under which a source contributes in
                                full: every result of the tool filter's source, or all user input.

                              - `BetaWebFetchURLSourceNone object`

                                The `url_sources` variant under which a source contributes nothing:
                                no result of the tool filter's source, or no user input.

                              - `BetaWebFetchURLSourceOnly object`

                                The tool filter variant under which only the named tools' results
                                contribute.

                              - `BetaWebFetchURLSourceExcept object`

                                The tool filter variant under which every result but the named
                                tools' contributes.

                            - `user_input: optional BetaWebFetchURLSourceAll or BetaWebFetchURLSourceNone`

                              Whether URLs in user messages are fetchable: "all" or "none".

                              - `BetaWebFetchURLSourceAll object`

                                The `url_sources` variant under which a source contributes in
                                full: every result of the tool filter's source, or all user input.

                              - `BetaWebFetchURLSourceNone object`

                                The `url_sources` variant under which a source contributes nothing:
                                no result of the tool filter's source, or no user input.

                        - `BetaWebSearchTool20260209 object`

                          - `type: "web_search_20260209"`

                          - `name: "web_search"`

                            Name of the tool.

                            This is how the tool will be called by the model and in `tool_use` blocks.

                          - `allowed_callers: optional array of "direct" or "code_execution_20250825" or "code_execution_20260120" or "code_execution_20260521"`

                            - `"direct"`

                            - `"code_execution_20250825"`

                            - `"code_execution_20260120"`

                            - `"code_execution_20260521"`

                          - `allowed_domains: optional array of string or null`

                            If provided, only these domains will be included in results. Cannot be used alongside `blocked_domains`.

                          - `blocked_domains: optional array of string or null`

                            If provided, these domains will never appear in results. Cannot be used alongside `allowed_domains`.

                          - `cache_control: optional BetaCacheControlEphemeral or null`

                            Create a cache control breakpoint at this content block.

                          - `defer_loading: optional boolean`

                            If true, tool will not be included in initial system prompt. Only loaded when returned via tool_reference from tool search.

                          - `max_uses: optional number or null`

                            Maximum number of times the tool can be used in the API request.

                            minimum: 1

                          - `strict: optional boolean`

                            When true, guarantees schema validation on tool names and inputs

                          - `user_location: optional BetaUserLocation or null`

                            Parameters for the user's location. Used to provide more relevant search results.

                        - `BetaWebFetchTool20260209 object`

                          - `type: "web_fetch_20260209"`

                          - `name: "web_fetch"`

                            Name of the tool.

                            This is how the tool will be called by the model and in `tool_use` blocks.

                          - `allowed_callers: optional array of "direct" or "code_execution_20250825" or "code_execution_20260120" or "code_execution_20260521"`

                            - `"direct"`

                            - `"code_execution_20250825"`

                            - `"code_execution_20260120"`

                            - `"code_execution_20260521"`

                          - `allowed_domains: optional array of string or null`

                            List of domains to allow fetching from

                          - `blocked_domains: optional array of string or null`

                            List of domains to block fetching from

                          - `cache_control: optional BetaCacheControlEphemeral or null`

                            Create a cache control breakpoint at this content block.

                          - `citations: optional BetaCitationsConfigParam or null`

                            Citations configuration for fetched documents. Citations are disabled by default.

                          - `defer_loading: optional boolean`

                            If true, tool will not be included in initial system prompt. Only loaded when returned via tool_reference from tool search.

                          - `max_content_tokens: optional number or null`

                            Maximum number of tokens used by including web page text content in the context. The limit is approximate and does not apply to binary content such as PDFs.

                            minimum: 1

                          - `max_uses: optional number or null`

                            Maximum number of times the tool can be used in the API request.

                            minimum: 1

                          - `strict: optional boolean`

                            When true, guarantees schema validation on tool names and inputs

                          - `url_sources: optional BetaWebFetchURLSources or null`

                            Which sources contribute to the set of URLs the tool may fetch. Omitted means every source.

                        - `BetaWebFetchTool20260309 object`

                          Web fetch tool with use_cache parameter for bypassing cached content.

                          - `type: "web_fetch_20260309"`

                          - `name: "web_fetch"`

                            Name of the tool.

                            This is how the tool will be called by the model and in `tool_use` blocks.

                          - `allowed_callers: optional array of "direct" or "code_execution_20250825" or "code_execution_20260120" or "code_execution_20260521"`

                            - `"direct"`

                            - `"code_execution_20250825"`

                            - `"code_execution_20260120"`

                            - `"code_execution_20260521"`

                          - `allowed_domains: optional array of string or null`

                            List of domains to allow fetching from

                          - `blocked_domains: optional array of string or null`

                            List of domains to block fetching from

                          - `cache_control: optional BetaCacheControlEphemeral or null`

                            Create a cache control breakpoint at this content block.

                          - `citations: optional BetaCitationsConfigParam or null`

                            Citations configuration for fetched documents. Citations are disabled by default.

                          - `defer_loading: optional boolean`

                            If true, tool will not be included in initial system prompt. Only loaded when returned via tool_reference from tool search.

                          - `max_content_tokens: optional number or null`

                            Maximum number of tokens used by including web page text content in the context. The limit is approximate and does not apply to binary content such as PDFs.

                            minimum: 1

                          - `max_uses: optional number or null`

                            Maximum number of times the tool can be used in the API request.

                            minimum: 1

                          - `strict: optional boolean`

                            When true, guarantees schema validation on tool names and inputs

                          - `url_sources: optional BetaWebFetchURLSources or null`

                            Which sources contribute to the set of URLs the tool may fetch. Omitted means every source.

                          - `use_cache: optional boolean`

                            Whether to use cached content. Set to false to bypass the cache and fetch fresh content. Only set to false when the user explicitly requests fresh content or when fetching rapidly-changing sources.

                        - `BetaWebSearchTool20260318 object`

                          - `type: "web_search_20260318"`

                          - `name: "web_search"`

                            Name of the tool.

                            This is how the tool will be called by the model and in `tool_use` blocks.

                          - `allowed_callers: optional array of "direct" or "code_execution_20250825" or "code_execution_20260120" or "code_execution_20260521"`

                            - `"direct"`

                            - `"code_execution_20250825"`

                            - `"code_execution_20260120"`

                            - `"code_execution_20260521"`

                          - `allowed_domains: optional array of string or null`

                            If provided, only these domains will be included in results. Cannot be used alongside `blocked_domains`.

                          - `blocked_domains: optional array of string or null`

                            If provided, these domains will never appear in results. Cannot be used alongside `allowed_domains`.

                          - `cache_control: optional BetaCacheControlEphemeral or null`

                            Create a cache control breakpoint at this content block.

                          - `defer_loading: optional boolean`

                            If true, tool will not be included in initial system prompt. Only loaded when returned via tool_reference from tool search.

                          - `max_uses: optional number or null`

                            Maximum number of times the tool can be used in the API request.

                            minimum: 1

                          - `response_inclusion: optional "full" or "excluded"`

                            How this tool's result blocks appear in the API response when the result was consumed by a completed code_execution call in the same turn. 'full' returns the complete content (default). 'excluded' drops the nested server_tool_use and result block pair entirely. Results from direct calls, or from code_execution calls that paused before completing, are always returned in full so they can be sent back on the next turn.

                            - `"full"`

                            - `"excluded"`

                          - `strict: optional boolean`

                            When true, guarantees schema validation on tool names and inputs

                          - `user_location: optional BetaUserLocation or null`

                            Parameters for the user's location. Used to provide more relevant search results.

                        - `BetaWebFetchTool20260318 object`

                          - `type: "web_fetch_20260318"`

                          - `name: "web_fetch"`

                            Name of the tool.

                            This is how the tool will be called by the model and in `tool_use` blocks.

                          - `allowed_callers: optional array of "direct" or "code_execution_20250825" or "code_execution_20260120" or "code_execution_20260521"`

                            - `"direct"`

                            - `"code_execution_20250825"`

                            - `"code_execution_20260120"`

                            - `"code_execution_20260521"`

                          - `allowed_domains: optional array of string or null`

                            List of domains to allow fetching from

                          - `blocked_domains: optional array of string or null`

                            List of domains to block fetching from

                          - `cache_control: optional BetaCacheControlEphemeral or null`

                            Create a cache control breakpoint at this content block.

                          - `citations: optional BetaCitationsConfigParam or null`

                            Citations configuration for fetched documents. Citations are disabled by default.

                          - `defer_loading: optional boolean`

                            If true, tool will not be included in initial system prompt. Only loaded when returned via tool_reference from tool search.

                          - `max_content_tokens: optional number or null`

                            Maximum number of tokens used by including web page text content in the context. The limit is approximate and does not apply to binary content such as PDFs.

                            minimum: 1

                          - `max_uses: optional number or null`

                            Maximum number of times the tool can be used in the API request.

                            minimum: 1

                          - `response_inclusion: optional "full" or "excluded"`

                            How this tool's result blocks appear in the API response when the result was consumed by a completed code_execution call in the same turn. 'full' returns the complete content (default). 'excluded' drops the nested server_tool_use and result block pair entirely. Results from direct calls, or from code_execution calls that paused before completing, are always returned in full so they can be sent back on the next turn.

                            - `"full"`

                            - `"excluded"`

                          - `strict: optional boolean`

                            When true, guarantees schema validation on tool names and inputs

                          - `url_sources: optional BetaWebFetchURLSources or null`

                            Which sources contribute to the set of URLs the tool may fetch. Omitted means every source.

                          - `use_cache: optional boolean`

                            Whether to use cached content. Set to false to bypass the cache and fetch fresh content. Only set to false when the user explicitly requests fresh content or when fetching rapidly-changing sources.

                        - `BetaAdvisorTool20260301 object`

                          - `type: "advisor_20260301"`

                          - `model: Model`

                            The model that will complete your prompt.

                            See [models](https://docs.anthropic.com/en/docs/models-overview) for additional details and options.

                            - `"claude-opus-5-6"`

                              Powerful intelligence for coding, knowledge work, and long-running agents

                            - `"claude-sonnet-5-6"`

                              Efficient model for coding and agents

                            - `"claude-fable-5-2"`

                              Built for the most ambitious work in coding, enterprise workflows, and the sciences

                            - `"claude-mythos-5-2"`

                              Built for the most demanding cybersecurity and life sciences research, available through verification programs

                            - `"claude-haiku-5-5"`

                              Fastest model for high-volume, real-time tasks

                            - `"claude-sonnet-5-5"`

                              Efficient model for coding and agents

                            - `"claude-fable-5-1"`

                              Frontier intelligence for ambitious tasks across coding, scientific discovery, and enterprise workflows

                            - `"claude-opus-5-5"`

                              Powerful intelligence for coding, knowledge work, and long-running agents

                            - `"claude-mythos-5-1"`

                              Our most capable model for cybersecurity and biology research, available through trusted access programs

                            - `"claude-sonnet-5"`

                              Efficient model for coding and agents

                            - `"claude-fable-5"`

                              Next generation of intelligence for the hardest knowledge work and coding problems

                            - `"claude-mythos-5"`

                              Most capable model for cybersecurity and biology research

                            - `"claude-opus-5"`

                              Powerful intelligence for long-running agents and coding

                            - `"claude-opus-4-8"`

                              Powerful intelligence for long-running agents and coding

                            - `"claude-opus-4-7"`

                              Powerful intelligence for long-running agents and coding

                            - `"claude-opus-4-6"`

                              Powerful intelligence for long-running agents and coding

                            - `"claude-sonnet-4-6"`

                              Best combination of speed and intelligence

                            - `"claude-haiku-4-5"`

                            - `"claude-haiku-4-5-20251001"`

                            - `"claude-opus-4-5"`

                              **Deprecated**: Will reach end-of-life on January 22, 2027. Please migrate to claude-opus-5-5. Visit https://docs.anthropic.com/en/docs/resources/model-deprecations for more information.

                              Powerful intelligence for long-running agents and coding

                            - `"claude-opus-4-5-20251101"`

                              **Deprecated**: Will reach end-of-life on January 22, 2027. Please migrate to claude-opus-5-5. Visit https://docs.anthropic.com/en/docs/resources/model-deprecations for more information.

                              Powerful intelligence for long-running agents and coding

                            - `string`

                          - `name: "advisor"`

                            Name of the tool.

                            This is how the tool will be called by the model and in `tool_use` blocks.

                          - `allowed_callers: optional array of "direct" or "code_execution_20250825" or "code_execution_20260120" or "code_execution_20260521"`

                            - `"direct"`

                            - `"code_execution_20250825"`

                            - `"code_execution_20260120"`

                            - `"code_execution_20260521"`

                          - `cache_control: optional BetaCacheControlEphemeral or null`

                            Create a cache control breakpoint at this content block.

                          - `caching: optional BetaCacheControlEphemeral or null`

                            Caching for the advisor's own prompt. When set, each advisor call writes a cache entry at the given TTL so subsequent calls in the same conversation read the stable prefix. When omitted, the advisor prompt is not cached.

                          - `defer_loading: optional boolean`

                            If true, tool will not be included in initial system prompt. Only loaded when returned via tool_reference from tool search.

                          - `max_tokens: optional number or null`

                            Bounds the advisor's total output (thinking + text) per call. When the advisor hits this cap, the returned advisor_result or advisor_redacted_result block carries stop_reason='max_tokens', and a truncation note is appended to the advice text the worker model sees (inside the encrypted blob in redacted mode). When set, the API also passes the advisor its remaining-token budget, so the advisor shapes its output toward the cap. When omitted, the advisor model's default output cap applies and the API doesn't pass a budget.

                            minimum: 1024

                          - `max_uses: optional number or null`

                            Maximum number of times the tool can be used in the API request.

                            minimum: 1

                          - `strict: optional boolean`

                            When true, guarantees schema validation on tool names and inputs

                        - `BetaToolSearchToolBM25_20251119 object`

                          - `type: "tool_search_tool_bm25_20251119" or "tool_search_tool_bm25"`

                            - `"tool_search_tool_bm25_20251119"`

                            - `"tool_search_tool_bm25"`

                          - `name: "tool_search_tool_bm25"`

                            Name of the tool.

                            This is how the tool will be called by the model and in `tool_use` blocks.

                          - `allowed_callers: optional array of "direct" or "code_execution_20250825" or "code_execution_20260120" or "code_execution_20260521"`

                            - `"direct"`

                            - `"code_execution_20250825"`

                            - `"code_execution_20260120"`

                            - `"code_execution_20260521"`

                          - `cache_control: optional BetaCacheControlEphemeral or null`

                            Create a cache control breakpoint at this content block.

                          - `defer_loading: optional boolean`

                            If true, tool will not be included in initial system prompt. Only loaded when returned via tool_reference from tool search.

                          - `strict: optional boolean`

                            When true, guarantees schema validation on tool names and inputs

                        - `BetaToolSearchToolRegex20251119 object`

                          - `type: "tool_search_tool_regex_20251119" or "tool_search_tool_regex"`

                            - `"tool_search_tool_regex_20251119"`

                            - `"tool_search_tool_regex"`

                          - `name: "tool_search_tool_regex"`

                            Name of the tool.

                            This is how the tool will be called by the model and in `tool_use` blocks.

                          - `allowed_callers: optional array of "direct" or "code_execution_20250825" or "code_execution_20260120" or "code_execution_20260521"`

                            - `"direct"`

                            - `"code_execution_20250825"`

                            - `"code_execution_20260120"`

                            - `"code_execution_20260521"`

                          - `cache_control: optional BetaCacheControlEphemeral or null`

                            Create a cache control breakpoint at this content block.

                          - `defer_loading: optional boolean`

                            If true, tool will not be included in initial system prompt. Only loaded when returned via tool_reference from tool search.

                          - `strict: optional boolean`

                            When true, guarantees schema validation on tool names and inputs

                        - `BetaMCPToolset object`

                          Configuration for a group of tools from an MCP server.

                          Allows configuring enabled status and defer_loading for all tools
                          from an MCP server, with optional per-tool overrides.

                          - `type: "mcp_toolset"`

                          - `mcp_server_name: string`

                            Name of the MCP server to configure tools for

                            minLength: 1, maxLength: 255

                          - `cache_control: optional BetaCacheControlEphemeral or null`

                            Create a cache control breakpoint at this content block.

                          - `configs: optional map[BetaMCPToolConfig] or null`

                            Configuration overrides for specific tools, keyed by tool name

                            - `defer_loading: optional boolean`

                            - `enabled: optional boolean`

                          - `default_config: optional BetaMCPToolDefaultConfig`

                            Default configuration applied to all tools from this server

                            - `defer_loading: optional boolean`

                            - `enabled: optional boolean`

                          - `tools: optional array of BetaMCPToolParam or null`

                            The server's tool listing, pinned: when present, the server is not asked for its tools before sampling and exactly these entries, with `default_config` and `configs` applied, are the toolset's tools. Copy it from the `mcp_tool_listing` block of an earlier response.

                            - `input_schema: map[unknown]`

                              The tool's input schema as the MCP server lists it, verbatim.

                            - `name: string`

                              The tool's name as the MCP server lists it (not prefixed with the server name).

                              minLength: 1

                            - `description: optional string or null`

                              The tool's description as the MCP server lists it.

                        - `BetaWaitTool20261101 object`

                          The tool that the model calls when it has nothing to do until a running
                          tool call has a result.

                          Declare it from the first request of a conversation, so that `tools` does not
                          change midway. A request must declare it once `messages` holds a `tool_result`
                          whose `status` is `running`, or a later result for the same call.

                          The API does not wait. After a `wait` call, send your next request when a
                          result is ready, or when any `timeout_seconds` in the `wait` call's input or
                          your `max_wait_seconds` has passed. In that request, answer the `wait` call
                          with a `tool_result` of its own, and send each ready result as a `tool_result`
                          with the `tool_use_id` of the call that it belongs to.

                          - `type: "wait_20261101"`

                          - `name: "wait"`

                            Name of the tool.

                            This is how the tool will be called by the model and in `tool_use` blocks.

                          - `cache_control: optional BetaCacheControlEphemeral or null`

                            Create a cache control breakpoint at this content block.

                          - `max_wait_seconds: optional number`

                            The longest that one wait may last, in seconds. The model is told this limit. The API does not enforce it, so your code must end the wait.

                            minimum: 1, maximum: 86400

                  - `cache_control: optional BetaCacheControlEphemeral or null`

                    Create a cache control breakpoint at this content block.

                - `BetaRequestToolRemovalBlock object`

                  Mid-conversation directive to withdraw a tool.

                  `tool` references a tool (or MCP toolset) by name: one declared in the
                  request's `tools` or defined earlier in `messages`. It is no longer
                  offered to the model from this point in the conversation onward.

                  - `type: "tool_removal"`

                  - `tool: BetaToolChangeToolReference or BetaToolChangeMCPToolReference or BetaToolChangeMCPToolsetReference`

                    - `BetaToolChangeToolReference object`

                      Reference to a single tool, by the name the model uses to call it: a
                      tool declared in `tools` or defined by an earlier `tool_addition`
                      block. Does not accept the composed `{server}_{name}` form the server
                      assigns to MCP-resolved tools; use `mcp_tool_reference` or
                      `mcp_toolset_reference` for those.

                    - `BetaToolChangeMCPToolReference object`

                      Reference to a single MCP tool by its server and remote name; the
                      same `server_name`/`name` pair `mcp_tool_use` carries.

                    - `BetaToolChangeMCPToolsetReference object`

                      Reference to every tool in the named MCP server's toolset.

                  - `cache_control: optional BetaCacheControlEphemeral or null`

                    Create a cache control breakpoint at this content block.

            - `BetaRequestToolAdditionBlock object`

              Mid-conversation directive to make a tool available.

              `tool` is a reference to a tool (or MCP toolset) declared in the
              request's `tools`. Under the `inline-tools-2026-09-15` beta it may
              instead be a reference to a tool defined earlier in `messages`, or a
              `tool_definition` object that carries an inline tool definition in
              `definition` (the same object a `tools` entry holds). An `mcp_toolset`
              definition also requires `mcp-client-2026-09-15` or a later MCP beta. The tool is
              offered to the model from this point in the conversation onward.

            - `BetaRequestToolRemovalBlock object`

              Mid-conversation directive to withdraw a tool.

              `tool` references a tool (or MCP toolset) by name: one declared in the
              request's `tools` or defined earlier in `messages`. It is no longer
              offered to the model from this point in the conversation onward.

            - `BetaMCPToolListingBlockParam object`

              The tool listing an MCP server returned while an earlier response was
              produced, as that response carried it. Send the assistant message back
              unchanged, this block included, and the server uses this listing for the
              matching `mcp_toolset` instead of asking the MCP server again.

              - `type: "mcp_tool_listing"`

              - `mcp_server_name: string`

                The name of the MCP server this listing came from, as `mcp_servers` declares it.

                minLength: 1, maxLength: 255

              - `tools: array of BetaMCPToolParam`

                The server's tools, exactly as the response listed them.

                - `input_schema: map[unknown]`

                  The tool's input schema as the MCP server lists it, verbatim.

                - `name: string`

                  The tool's name as the MCP server lists it (not prefixed with the server name).

                  minLength: 1

                - `description: optional string or null`

                  The tool's description as the MCP server lists it.

            - `BetaFallbackBlockParam object`

              A `fallback` block echoed back from a prior response.

              Accepted in `messages[].content` and not rendered into the prompt; not
              validated against the request's `fallbacks` chain or top-level `model`.

              When you send the assistant turn back, keep this block in its
              original position. The block marks the boundary between content produced
              before and after a fallback hop, and the server relies on that boundary
              to validate the turn: when thinking runs flank the boundary, omitting
              the block merges them into one span the server cannot validate (the
              request is rejected), and moving it into the middle of a single run is
              likewise rejected; between non-thinking blocks the block's placement has
              no effect on thinking validation.

              Some blocks from before the turn's final `fallback` block must be left
              out when you send the turn back, and no `tool_result` is sent for a
              `tool_use` block you left out.

              See the [refusals and fallback guide](https://platform.claude.com/docs/en/build-with-claude/refusals-and-fallback?sdk=http#continuing-the-conversation) to learn which blocks to keep.

              - `type: "fallback"`

              - `from: BetaFallbackInfoParam`

                Identifies one hop of a fallback transition.

                - `model: Model`

                  The model that will complete your prompt.

                  See [models](https://docs.anthropic.com/en/docs/models-overview) for additional details and options.

              - `to: BetaFallbackInfoParam`

                Identifies one hop of a fallback transition.

              - `trigger: optional unknown`

                The response block's `trigger`, echoed verbatim. Accepted and ignored by the server; any object or `null` is allowed.

        - `role: "user"`

      - `BetaAssistantMessageParam object`

        - `content: BetaMessageContentParam`

        - `role: "assistant"`

      - `BetaSystemMessageParam object`

        - `role: "system"`

        - `clear_at: optional "next_user_message" or "never" or null`

          How long this system message's text stays in front of the model. `"never"` (the default) renders it on every request that includes it. `"next_user_message"` renders it only for the user turn it follows: once a later `role: "user"` message exists in `messages` the message stays in the array (send it unchanged) but is no longer shown to the model. Only permitted on `role: "system"` messages.

          - `"next_user_message"`

          - `"never"`

        - `content: optional string or array of BetaTextBlockParam or BetaRequestToolAdditionBlock or BetaRequestToolRemovalBlock`

          - `string`

          - `Blocks = array of BetaTextBlockParam or BetaRequestToolAdditionBlock or BetaRequestToolRemovalBlock`

            - `BetaTextBlockParam object`

            - `BetaRequestToolAdditionBlock object`

              Mid-conversation directive to make a tool available.

              `tool` is a reference to a tool (or MCP toolset) declared in the
              request's `tools`. Under the `inline-tools-2026-09-15` beta it may
              instead be a reference to a tool defined earlier in `messages`, or a
              `tool_definition` object that carries an inline tool definition in
              `definition` (the same object a `tools` entry holds). An `mcp_toolset`
              definition also requires `mcp-client-2026-09-15` or a later MCP beta. The tool is
              offered to the model from this point in the conversation onward.

            - `BetaRequestToolRemovalBlock object`

              Mid-conversation directive to withdraw a tool.

              `tool` references a tool (or MCP toolset) by name: one declared in the
              request's `tools` or defined earlier in `messages`. It is no longer
              offered to the model from this point in the conversation onward.

        - `output_config: optional BetaSystemMessageOutputConfig or null`

          Per-message output configuration on a role:"system" input message.

          Fields here apply per-turn; `format` remains top-level only. An
          empty `{}` is accepted on a message that carries content; a message
          with neither content nor output_config fields is rejected.

          - `effort: optional "low" or "medium" or "high" or 2 more or null`

            How much effort the model should put into its response. Higher effort levels may result in more thorough analysis but take longer.

            Valid values are `low`, `medium`, `high`, `xhigh`, or `max`.

            - `"low"`

            - `"medium"`

            - `"high"`

            - `"xhigh"`

            - `"max"`

    - `model: Model`

      The model that will complete your prompt.

      See [models](https://docs.anthropic.com/en/docs/models-overview) for additional details and options.

    - `billing_policy: optional BetaBillingPolicy or null`

      Declares which organization is billed for this request. `{"type": "billing_policy", "bill_to": "user_profile"}` bills the customer behind the user profile named in the `anthropic-user-profile-id` header, instead of your organization. If that customer has not linked an Anthropic organization to the profile, or has not allowed your organization to bill it, the request is rejected rather than billed to you. Omit the field, or send `"bill_to": "self"` (the default), to be billed as usual.

      Message Batches does not currently support billing the customer behind a user profile. In a batch, omit the field or send `"bill_to": "self"`. A request in a batch that sets `"bill_to": "user_profile"` gets an `errored` result with an `invalid_request_error`, nobody is billed for it, and the batch's other requests run as usual.

      - `type: "billing_policy"`

      - `bill_to: optional BetaBillTo`

        Who is billed. `self`, the default, bills your organization, as if `billing_policy` were omitted. `user_profile` bills the customer behind the user profile the request names; if that customer has not linked an Anthropic organization to the profile, or has not allowed your organization to bill it, the request is rejected rather than billed to you.

        - `"self"`

        - `"user_profile"`

    - `cache_control: optional BetaCacheControlEphemeral or null`

      Top-level cache control automatically applies a cache_control marker to the last cacheable block in the request.

    - `compaction: optional BetaCompactionConfig or null`

      Compaction configuration.

      When set on `POST /v1/messages`, the request is a compaction request: the conversation in `messages` is summarized and the response holds only the resulting `compaction` block (`stop_reason` `"compaction"`), which later requests send first in `messages` in place of the messages it summarizes. `POST /v1/messages/count_tokens` accepts this parameter and ignores it: the count it returns is for the conversation in `messages` as sent. Cannot be combined with `context_management`.

      - `type: "summarize"`

      - `instructions: optional string or null`

        Replaces the server's default summarization prompt for this request. An empty or whitespace-only value counts as absent.

        maxLength: 16384

    - `container: optional BetaContainerParams or string or null`

      Container identifier for reuse across requests.

      - `BetaContainerParams object`

        Container parameters with skills to be loaded.

        - `id: optional string or null`

          Container id

        - `skills: optional array of BetaSkillParams or null`

          List of skills to load in the container

          maxItems: 20

          - `type: "anthropic" or "custom"`

            Type of skill - either 'anthropic' (built-in) or 'custom' (user-defined)

            - `"anthropic"`

            - `"custom"`

          - `skill_id: string`

            Skill ID

            minLength: 1, maxLength: 64

          - `version: optional string`

            Skill version or 'latest' for most recent version

            minLength: 1, maxLength: 64

      - `string`

    - `context_management: optional BetaContextManagementConfig or null`

      Context management configuration.

      This allows you to control how Claude manages context across multiple requests, such as whether to clear function results or not.

      - `edits: optional array of BetaClearToolUses20250919Edit or BetaClearThinking20251015Edit or BetaCompact20260112Edit`

        List of context management edits to apply

        - `BetaClearToolUses20250919Edit object`

          - `type: "clear_tool_uses_20250919"`

          - `clear_at_least: optional BetaInputTokensClearAtLeast or null`

            Minimum number of tokens that must be cleared when triggered. Context will only be modified if at least this many tokens can be removed.

            - `type: "input_tokens"`

            - `value: number`

              minimum: 0

          - `clear_tool_inputs: optional boolean or array of string or null`

            Whether to clear all tool inputs (bool) or specific tool inputs to clear (list)

            - `boolean`

            - `array of string`

          - `exclude_tools: optional array of string or null`

            Tool names whose uses are preserved from clearing

          - `keep: optional BetaToolUsesKeep`

            Number of tool uses to retain in the conversation

            - `type: "tool_uses"`

            - `value: number`

              minimum: 0

          - `trigger: optional BetaInputTokensTrigger or BetaToolUsesTrigger`

            Condition that triggers the context management strategy

            - `BetaInputTokensTrigger object`

              - `type: "input_tokens"`

              - `value: number`

                minimum: 1

            - `BetaToolUsesTrigger object`

              - `type: "tool_uses"`

              - `value: number`

                minimum: 1

        - `BetaClearThinking20251015Edit object`

          - `type: "clear_thinking_20251015"`

          - `keep: optional BetaThinkingTurns or BetaAllThinkingTurns or "all"`

            Number of most recent assistant turns to keep thinking blocks for. Older turns will have their thinking blocks removed.

            - `BetaThinkingTurns object`

              - `type: "thinking_turns"`

              - `value: number`

                minimum: 1

            - `BetaAllThinkingTurns object`

              - `type: "all"`

            - `"all"`

        - `BetaCompact20260112Edit object`

          Automatically compact older context when reaching the configured trigger threshold.

          - `type: "compact_20260112"`

          - `instructions: optional string or null`

            Additional instructions for summarization.

          - `pause_after_compaction: optional boolean`

            Whether to pause after compaction and return the compaction block to the user.

          - `trigger: optional BetaInputTokensTrigger or null`

            When to trigger compaction. Defaults to 150000 input tokens.

    - `diagnostics: optional BetaDiagnosticsParam or null`

      Request-level diagnostics. Supply `previous_message_id` to have the response include `diagnostics.cache_miss_reason` explaining any prompt-cache divergence from that prior request.

      - `previous_message_id: optional string or null`

        The `id` (`msg_...`) from this client's previous /v1/messages response. The server compares that request's prompt fingerprint against this one and returns `diagnostics.cache_miss_reason` when the prompt-cache prefix could not be reused. Pass `null` on the first turn to opt in without a prior message to compare.

        maxLength: 256

    - `fallback_credit_token: optional string or BetaFallbackCreditTokenParam or null`

      The `fallback_credit_token` from a prior refusal's `stop_details`.

      When a preceding request was refused and returned a `fallback_credit_token`,
      pass that code here on the retry to have the retry's cache-creation tokens
      for the prefix that was warm on the refused model billed at the cache-read
      rate. Must be redeemed by the same organization and workspace, with the same
      request body (optionally extended by one appended `assistant` message whose
      content is the partial text — with any trailing whitespace stripped from
      the final text block — and paired server-tool blocks streamed before the
      refusal; the appended-assistant form is not available for requests with
      `output_format` set or forced `tool_choice`), on an eligible fallback
      model, on the same platform,
      and within 5 minutes of the refusal; a mismatch is a 400. A token minted
      mid-server-tool-loop whose partial content was continuable may only be
      redeemed with the appended-assistant form — if an exact-body retry is
      rejected with a 400 saying the token must be redeemed by continuing the
      partial response, retry with the appended-assistant form instead.

      When the appended-assistant form is used on a model that otherwise disallows
      assistant-turn prefill, this token also authorizes that one prefill.

      - `string`

      - `BetaFallbackCreditTokenParam object`

        Object form of `fallback_credit_token`: the token plus a redemption
        mode.

        Requires `anthropic-beta: fallback-credit-2026-07-01`; without that
        header the field accepts the bare string only. The bare string and the
        mode-less object are equivalent (both select `strict`), so wrapping
        an existing token changes nothing by itself.

        - `token: string`

          The opaque `fallback_credit_token` from a prior refusal's `stop_details` — the same string the bare-string form carries.

          minLength: 1, maxLength: 2048

        - `mode: optional "strict" or "best_effort"`

          How a failing token affects the retry. `strict` (the default, and the bare-string behavior): a failing redemption is a 400 and the retry is not served. `best_effort`: the retry is served either way — a token-layer failure no longer rejects the request; the retry proceeds at normal price and the outcome is reported on the response's `usage.fallback_credit`. Two failures stay hard in both modes: a malformed token, and combining `fallback_credit_token` with `fallbacks`.

          - `"strict"`

          - `"best_effort"`

    - `fallbacks: optional BetaFallbacksParam or null`

      Opt-in server-side retry on one or more substitute models when the requested model declines for policy reasons. Tried in order: if the first entry also declines, the second is tried, and so on. Some models don't support fallbacks; on those models, a list of fallback models returns a 400 error. See [Server-side fallback](https://platform.claude.com/docs/en/build-with-claude/refusals-and-fallback?sdk=http#server-side-fallback). The string "default" requests the requested model's server-defined default fallback configuration. On a model that doesn't support fallbacks, the request runs on the requested model alone, so a declined request stays declined.

      - `array of BetaFallbackParam`

        - `model: Model`

          The model that will complete your prompt.

          See [models](https://docs.anthropic.com/en/docs/models-overview) for additional details and options.

        - `max_tokens: optional number or null`

          The `max_tokens` for the fallback attempt that uses this `fallbacks` entry's `model`, in place of the request's `max_tokens`. If you leave it out or set it to `null`, the attempt uses the request's `max_tokens`.

          See the [refusals and fallback guide](https://platform.claude.com/docs/en/build-with-claude/refusals-and-fallback?sdk=http#naming-your-own-fallback-models) to learn more about fallback entries.

        - `output_config: optional BetaOutputConfig or null`

          Output parameters for the fallback attempt that uses this `fallbacks` entry's `model`, combined with the request's `output_config` one field at a time.

          - `format`: If you leave it out, the attempt uses the request's `format`. If you set it to `null`, the attempt runs without a format.
          - `effort`: If you leave it out, the attempt uses the request's `effort` when `model` supports that level with the attempt's `thinking`. If the request doesn't set `effort`, if `model` doesn't support the level, or if you set `effort` to `null`, the attempt runs at the default effort of `model`.
          - `task_budget`: If you leave it out, the attempt uses the request's `task_budget` when `model` accepts a task budget of that size. If the request doesn't set `task_budget`, if `model` doesn't accept it, or if you set `task_budget` to `null`, the attempt runs without a task budget.

          Set `output_config` to `null` to run the attempt without a format or a task budget, at the default effort of `model`.

          These rules apply with the `server-side-fallback-2026-07-01` beta header.

          - `effort: optional "low" or "medium" or "high" or 2 more or null`

            How much effort the model should put into its response. Higher effort levels may result in more thorough analysis but take longer.

            Valid values are `low`, `medium`, `high`, `xhigh`, or `max`.

            - `"low"`

            - `"medium"`

            - `"high"`

            - `"xhigh"`

            - `"max"`

          - `format: optional BetaJSONOutputFormat or null`

            A schema to specify Claude's output format in responses. See [structured outputs](https://platform.claude.com/docs/en/build-with-claude/structured-outputs?sdk=http)

            - `type: "json_schema"`

            - `schema: map[unknown]`

              The JSON schema of the format

          - `task_budget: optional BetaTokenTaskBudget or null`

            Configuration for token budget tracking across contexts.

            - `type: "tokens"`

              The budget type. Currently only 'tokens' is supported.

            - `total: number`

              Total token budget across all contexts in the session.

              minimum: 1024

            - `remaining: optional number or null`

              Remaining tokens in the budget. Use this to track usage across contexts when implementing compaction client-side. Defaults to total if not provided.

              minimum: 0

        - `speed: optional "standard" or "fast" or null`

          The inference speed mode for the fallback attempt that uses this `fallbacks` entry's `model`. If you leave it out, the attempt runs at `fast` speed only when the request sets `speed` to `fast` and your organization can use fast mode on `model`.

          Otherwise, or when you set this field to `null`, the attempt runs at `standard` speed.

          These rules apply with the `server-side-fallback-2026-07-01` beta header.

          - `"standard"`

          - `"fast"`

        - `thinking: optional BetaThinkingConfigEnabled or BetaThinkingConfigDisabled or BetaThinkingConfigBetweenTools or BetaThinkingConfigAdaptive or null`

          The thinking configuration for the fallback attempt that uses this `fallbacks` entry's `model`. If you leave it out, the attempt uses the request's `thinking` when `model` supports that thinking `type`.

          If you leave it out and the request's thinking `type` is `between_tools` but `model` doesn't support `between_tools`, the attempt uses `disabled` if `model` supports it. Otherwise, if `model` doesn't support the request's thinking `type`, if the request doesn't set `thinking`, or if you set this field to `null`, the attempt uses the thinking `type` that `model` uses when a request leaves out `thinking`. The request's `thinking.display` still applies where `model` allows it.

          These rules apply with the `server-side-fallback-2026-07-01` beta header.

          - `BetaThinkingConfigEnabled object`

            - `type: "enabled"`

            - `budget_tokens: number`

              Determines how many tokens Claude can use for its internal reasoning process. Larger budgets can enable more thorough analysis for complex problems, improving response quality.

              Must be ≥1024 and less than `max_tokens`.

              See [extended thinking](https://platform.claude.com/docs/en/build-with-claude/extended-thinking?sdk=http) for details.

              minimum: 1024

            - `block_binding: optional BetaThinkingBlockBinding or null`

              Controls for block binding: what happens when a thinking block this request sends back fails the conversation check. `null`, absent or an empty object means every default.

              - `prefix_mismatch_behavior: optional BetaThinkingPrefixMismatchBehavior or null`

                "error" (default) | "drop_block". What happens when a thinking block in `messages` fails the conversation check (it was created in a different conversation, or the messages before it have changed since). "error" fails the request with a 400 error. "drop_block" removes the failing blocks and the request proceeds; each removal is reported in `input_transformations`.

                - `"error"`

                - `"drop_block"`

            - `display: optional "summarized" or "omitted" or "updates" or "titles" or null`

              Controls how thinking content appears in the response. When set to `summarized`, thinking is returned normally. When set to `omitted`, thinking content is redacted but a signature is returned for multi-turn continuity. The default depends on the model; see [Controlling thinking display](https://platform.claude.com/docs/en/build-with-claude/thinking?sdk=http#controlling-thinking-display).

              - `"summarized"`

              - `"omitted"`

              - `"updates"`

              - `"titles"`

          - `BetaThinkingConfigDisabled object`

            - `type: "disabled"`

          - `BetaThinkingConfigBetweenTools object`

            - `type: "between_tools"`

          - `BetaThinkingConfigAdaptive object`

            - `type: "adaptive"`

            - `block_binding: optional BetaThinkingBlockBinding or null`

              Controls for block binding: what happens when a thinking block this request sends back fails the conversation check. `null`, absent or an empty object means every default.

            - `display: optional "summarized" or "omitted" or "updates" or "titles" or null`

              Controls how thinking content appears in the response. When set to `summarized`, thinking is returned normally. When set to `omitted`, thinking content is redacted but a signature is returned for multi-turn continuity. The default depends on the model; see [Controlling thinking display](https://platform.claude.com/docs/en/build-with-claude/thinking?sdk=http#controlling-thinking-display).

              - `"summarized"`

              - `"omitted"`

              - `"updates"`

              - `"titles"`

      - `"default"`

    - `inference_geo: optional string or null`

      Specifies the geographic region for inference processing. If not specified, the workspace's `default_inference_geo` is used.

    - `mcp_servers: optional array of BetaRequestMCPServerURLDefinition`

      MCP servers to be utilized in this request

      maxItems: 20

      - `type: "url"`

      - `name: string`

      - `url: string`

      - `authorization_token: optional string or null`

      - `tool_configuration: optional BetaRequestMCPServerToolConfiguration or null`

        - `allowed_tools: optional array of string or null`

        - `enabled: optional boolean or null`

    - `metadata: optional BetaMetadata`

      An object describing metadata about the request.

      - `user_id: optional string or null`

        An external identifier for the user who is associated with the request.

        This should be a uuid, hash value, or other opaque identifier. Anthropic may use this id to help detect abuse. Do not include any identifying information such as name, email address, or phone number.

        maxLength: 512

    - `output_config: optional BetaOutputConfig`

      Configuration options for the model's output, such as the output format.

    - `resumption: optional BetaResumptionParam or null`

      With `{"type": "enabled"}`, a response that stops at `max_tokens`, the server timeout, `pause_turn` or a refusal leaves any incomplete block out of `content`, and `stop_details.resumption` says whether a token continues the turn. After a refusal, the token is for another model. `{"type": "disabled"}`, the default, returns no token.

      - `BetaResumptionEnabled object`

        Pause the turn at a limit.

        - `type: "enabled"`

        - `token: optional string or null`

          The token in `stop_details.resumption` of the response that this request continues.

      - `BetaResumptionDisabled object`

        End the response at a limit.

        - `type: "disabled"`

    - `server_timeout_minutes: optional number or null`

      How many minutes the server works on the request: an integer from 15 to 60. The default is 60. The value is an upper bound and is not precise. A request that is still running at the timeout ends in a `timeout_error`. With `resumption` enabled, it ends with `stop_reason: "server_timeout"` instead, unless it has no new output or the server cannot stop it cleanly. A client that enables `resumption` can set its own timeout to the same value.

      minimum: 15, maximum: 60

    - `service_tier: optional "auto" or "standard_only"`

      Determines whether to use priority capacity (if available) or standard capacity for this request.

      Anthropic offers different levels of service for your API requests. See [service-tiers](https://platform.claude.com/docs/en/api/service-tiers?sdk=http) for details.

      - `"auto"`

      - `"standard_only"`

    - `speed: optional "standard" or "fast" or null`

      The inference speed mode for this request. `"fast"` enables high output-tokens-per-second inference.

      Some models require the `fast-mode-2026-02-01` beta header when `speed` is `"fast"`. See [fast mode](https://platform.claude.com/docs/en/build-with-claude/fast-mode?sdk=http) for which models.

      - `"standard"`

      - `"fast"`

    - `stop_sequences: optional array of string`

      Custom text sequences that will cause the model to stop generating.

      Our models will normally stop when they have naturally completed their turn, which will result in a response `stop_reason` of `"end_turn"`.

      If you want the model to stop generating when it encounters custom strings of text, you can use the `stop_sequences` parameter. If the model encounters one of the custom sequences, the response `stop_reason` value will be `"stop_sequence"` and the response `stop_sequence` value will contain the matched stop sequence.

    - `stream: optional boolean`

      Whether to incrementally stream the response using server-sent events. When `true`, SDKs return a raw event stream.

      In the TypeScript, Python and Ruby SDKs, the recommended way to stream is `messages.stream()`. It sets `stream` for you and accumulates the events into the final message. See [Streaming with SDKs](https://platform.claude.com/docs/en/build-with-claude/streaming?sdk=http#streaming-with-sdks) for an example in each language.

    - `system: optional string or array of BetaTextBlockParam`

      System prompt.

      A system prompt is a way of providing context and instructions to Claude, such as specifying a particular goal or role. See our [guide to system prompts](https://platform.claude.com/docs/en/build-with-claude/prompt-engineering/claude-prompting-best-practices?sdk=http#give-claude-a-role).

      - `string`

      - `array of BetaTextBlockParam`

        - `type: "text"`

        - `text: string`

          minLength: 1

        - `cache_control: optional BetaCacheControlEphemeral or null`

          Create a cache control breakpoint at this content block.

        - `citations: optional array of BetaTextCitationParam or null`

    - `thinking: optional BetaThinkingConfigParam`

      Configuration for Claude's thinking.

      With `{"type": "adaptive"}`, Claude decides when and how much to think. With `{"type": "enabled"}` (manual extended thinking), you set a `budget_tokens` of at least 1,024. Thinking tokens count toward your `max_tokens` limit.

      Which `type` values are accepted, and what happens when you omit `thinking`, depend on the model. See [thinking](https://platform.claude.com/docs/en/build-with-claude/thinking?sdk=http#configuring-thinking) for each model's behavior.

      - `BetaThinkingConfigEnabled object`

      - `BetaThinkingConfigDisabled object`

      - `BetaThinkingConfigBetweenTools object`

      - `BetaThinkingConfigAdaptive object`

    - `thread: optional BetaMessageThreadParam or null`

      Server-held conversation state (a Thread). `{"type": "create"}` asks the server to hold this conversation's state under the response's `id`; `{"type": "continue", "previous_message_id": ...}` resumes from a previous response so only the new turn's messages are sent. The response shape is unchanged.

      - `BetaThreadCreateParams object`

        Start holding conversation state under this response's `id`.

        - `type: "create"`

      - `BetaThreadContinueParams object`

        Resume from the response named by `previous_message_id`.

        - `type: "continue"`

        - `previous_message_id: string`

          The `id` of the previous response in this Thread.

    - `tool_choice: optional BetaToolChoice`

      How the model should use the provided tools. The model can use a specific tool, any available tool, decide by itself, or not use tools at all.

      - `BetaToolChoiceAuto object`

        The model will automatically decide whether to use tools.

        - `type: "auto"`

        - `disable_parallel_tool_use: optional boolean`

          Whether to disable parallel tool use.

          Defaults to `false`. If set to `true`, the model will output at most one tool use.

      - `BetaToolChoiceAny object`

        The model will use any available tools.

        - `type: "any"`

        - `disable_parallel_tool_use: optional boolean`

          Whether to disable parallel tool use.

          Defaults to `false`. If set to `true`, the model will output exactly one tool use.

      - `BetaToolChoiceTool object`

        The model will use the specified tool with `tool_choice.name`.

        - `type: "tool"`

        - `name: string`

          The name of the tool to use.

        - `disable_parallel_tool_use: optional boolean`

          Whether to disable parallel tool use.

          Defaults to `false`. If set to `true`, the model will output exactly one tool use.

      - `BetaToolChoiceNone object`

        The model will not be allowed to use tools.

        - `type: "none"`

    - `tools: optional array of BetaToolUnion`

      Definitions of tools that the model may use.

      If you include `tools` in your API request, the model may return `tool_use` content blocks that represent the model's use of those tools. You can then run those tools using the tool input generated by the model and then optionally return results back to the model using `tool_result` content blocks.

      There are two types of tools: **client tools** and **server tools**. The behavior described below applies to client tools. For [server tools](https://platform.claude.com/docs/en/agents-and-tools/tool-use/server-tools?sdk=http), see their individual documentation as each has its own behavior (e.g., the [web search tool](https://platform.claude.com/docs/en/agents-and-tools/tool-use/web-search-tool?sdk=http)).

      Each tool definition includes:

      * `name`: Name of the tool.
      * `description`: Optional, but strongly-recommended description of the tool.
      * `input_schema`: [JSON schema](https://json-schema.org/draft/2020-12) for the tool `input` shape that the model will produce in `tool_use` output content blocks.

      For example, if you defined `tools` as:

      ```json
      [
        {
          "name": "get_stock_price",
          "description": "Get the current stock price for a given ticker symbol.",
          "input_schema": {
            "type": "object",
            "properties": {
              "ticker": {
                "type": "string",
                "description": "The stock ticker symbol, e.g. AAPL for Apple Inc."
              }
            },
            "required": ["ticker"]
          }
        }
      ]
      ```

      And then asked the model "What's the S&P 500 at today?", the model might produce `tool_use` content blocks in the response like this:

      ```json
      [
        {
          "type": "tool_use",
          "id": "toolu_01D7FLrfh4GYq7yT1ULFeyMV",
          "name": "get_stock_price",
          "input": { "ticker": "^GSPC" }
        }
      ]
      ```

      You might then run your `get_stock_price` tool with `{"ticker": "^GSPC"}` as an input, and return the following back to the model in a subsequent `user` message:

      ```json
      [
        {
          "type": "tool_result",
          "tool_use_id": "toolu_01D7FLrfh4GYq7yT1ULFeyMV",
          "content": "259.75 USD"
        }
      ]
      ```

      Tools can be used for workflows that include running client-side tools and functions, or more generally whenever you want the model to produce a particular JSON structure of output.

      See our [guide](https://platform.claude.com/docs/en/agents-and-tools/tool-use/overview?sdk=http) for more details.

      - `BetaTool object`

      - `BetaToolBash20241022 object`

      - `BetaToolBash20250124 object`

      - `BetaCodeExecutionTool20250522 object`

      - `BetaCodeExecutionTool20250825 object`

      - `BetaCodeExecutionTool20260120 object`

        A `tools` entry for the code execution tool, version `code_execution_20260120`. It adds REPL state persistence to version `code_execution_20250825`.

        REPL state persistence applies with programmatic tool calling. With it, the Python interpreter state, such as variable bindings, persists across requests that reuse the container.

        See the [code execution tool guide](https://platform.claude.com/docs/en/agents-and-tools/tool-use/code-execution-tool?sdk=http#tool-versions) to learn what each tool version adds.

      - `BetaCodeExecutionTool20260521 object`

        Code execution tool with REPL state persistence.

      - `BetaBrowserToolset20260801 object`

        The browser toolset: a single `tools[]` entry (carrying no
        `name`) that declares the browser tool family. The model is served
        the family's tool with any members disabled via `configs` removed
        from its schema.

      - `BetaToolComputerUse20241022 object`

      - `BetaMemoryTool20250818 object`

      - `BetaToolComputerUse20250124 object`

      - `BetaToolTextEditor20241022 object`

      - `BetaToolComputerUse20251124 object`

      - `BetaComputerToolset20260801 object`

        The computer toolset: a single `tools[]` entry (carrying no
        `name`) that declares the computer tool family. The model is
        served the family's tool with any members disabled via `configs`
        removed from its schema. Every member is enabled by default, zoom
        included. The single-tool options `display_number` and
        `enable_zoom` are not fields of a toolset entry — it carries only
        `type`, `configs`, and `cache_control`; zoom is controlled
        via `configs.zoom.enabled`.

      - `BetaToolTextEditor20250124 object`

      - `BetaToolTextEditor20250429 object`

      - `BetaToolTextEditor20250728 object`

      - `BetaWebSearchTool20250305 object`

      - `BetaWebFetchTool20250910 object`

      - `BetaWebSearchTool20260209 object`

      - `BetaWebFetchTool20260209 object`

      - `BetaWebFetchTool20260309 object`

        Web fetch tool with use_cache parameter for bypassing cached content.

      - `BetaWebSearchTool20260318 object`

      - `BetaWebFetchTool20260318 object`

      - `BetaAdvisorTool20260301 object`

      - `BetaToolSearchToolBM25_20251119 object`

      - `BetaToolSearchToolRegex20251119 object`

      - `BetaMCPToolset object`

        Configuration for a group of tools from an MCP server.

        Allows configuring enabled status and defer_loading for all tools
        from an MCP server, with optional per-tool overrides.

      - `BetaWaitTool20261101 object`

        The tool that the model calls when it has nothing to do until a running
        tool call has a result.

        Declare it from the first request of a conversation, so that `tools` does not
        change midway. A request must declare it once `messages` holds a `tool_result`
        whose `status` is `running`, or a later result for the same call.

        The API does not wait. After a `wait` call, send your next request when a
        result is ready, or when any `timeout_seconds` in the `wait` call's input or
        your `max_wait_seconds` has passed. In that request, answer the `wait` call
        with a `tool_result` of its own, and send each ready result as a `tool_result`
        with the `tool_use_id` of the call that it belongs to.

    - `output_format: optional BetaJSONOutputFormat or null`

      **Deprecated**: Use `output_config.format` instead. This parameter will be removed in a future release.

      A schema to specify Claude's output format in responses. `output_config.format` replaces this parameter. See [structured outputs](https://platform.claude.com/docs/en/build-with-claude/structured-outputs?sdk=http)

#### Returns

- `BetaMessageBatch object`

  - `type: "message_batch"`

    Object type.

    For Message Batches, this is always `"message_batch"`.

    default: message_batch

  - `id: string`

    Unique object identifier.

    The format and length of IDs may change over time.

  - `archived_at: string or null`

    RFC 3339 datetime string representing the time at which the Message Batch was archived and its results became unavailable.

    format: date-time

  - `cancel_initiated_at: string or null`

    RFC 3339 datetime string representing the time at which cancellation was initiated for the Message Batch. Specified only if cancellation was initiated.

    format: date-time

  - `created_at: string`

    RFC 3339 datetime string representing the time at which the Message Batch was created.

    format: date-time

  - `ended_at: string or null`

    RFC 3339 datetime string representing the time at which processing for the Message Batch ended. Specified only once processing ends.

    Processing ends when every request in a Message Batch has either succeeded, errored, canceled, or expired.

    format: date-time

  - `expires_at: string`

    RFC 3339 datetime string representing the time at which the Message Batch will expire and end processing, which is 24 hours after creation.

    format: date-time

  - `processing_status: "in_progress" or "canceling" or "ended"`

    Processing status of the Message Batch.

    - `"in_progress"`

    - `"canceling"`

    - `"ended"`

  - `request_counts: BetaMessageBatchRequestCounts`

    Tallies requests within the Message Batch, categorized by their status.

    Requests start as `processing` and move to one of the other statuses only once processing of the entire batch ends. The sum of all values always matches the total number of requests in the batch.

    - `canceled: number`

      Number of requests in the Message Batch that have been canceled.

      This is zero until processing of the entire Message Batch has ended.

      default: 0

    - `errored: number`

      Number of requests in the Message Batch that encountered an error.

      This is zero until processing of the entire Message Batch has ended.

      default: 0

    - `expired: number`

      Number of requests in the Message Batch that have expired.

      This is zero until processing of the entire Message Batch has ended.

      default: 0

    - `processing: number`

      Number of requests in the Message Batch that are processing.

      default: 0

    - `succeeded: number`

      Number of requests in the Message Batch that have completed successfully.

      This is zero until processing of the entire Message Batch has ended.

      default: 0

  - `results_url: string or null`

    URL to a `.jsonl` file containing the results of the Message Batch requests. Specified only once processing ends.

    Results in the file are not guaranteed to be in the same order as requests. Use the `custom_id` field to match results to requests.

#### Errors

Any method can also return the general [HTTP errors](https://platform.claude.com/docs/en/api/errors?sdk=http).

Each code below is the value of `error.details.error_code` in the response body.

- `claude_code_key_creator_not_member` (HTTP status 400)

  The API key belongs to the Claude Code workspace, and the user who created it is no longer a member of the organization or of that workspace.

- `cmek_key_disabled` (HTTP status 400)

  The workspace's customer-managed encryption key is disabled or revoked. Re-enable the key, then retry.

- `organization_on_hold` (HTTP status 400)

  Anthropic has disabled the organization for trust and safety reasons. An organization disabled for any other reason, such as billing, does not get this code. `appeal_url`, when present, is where the organization can appeal.

- `workspace_human_review_disabled` (HTTP status 400)

  The request's Workspace has Human Review turned off, and this operation is not available there. Use a Workspace with Human Review on.

- `linked_billing_required` (HTTP status 403)

  The organization can only send requests that are billed to a customer through Linked billing. This request doesn't bill a user profile, or it bills one that's linked to the organization itself. Set `billing_policy.bill_to` to `"user_profile"` and name the customer's user profile in the `anthropic-user-profile-id` header.

- `enforced_spend_limit_reached` (HTTP status 429)

  The organization has crossed the monthly API usage threshold of its API tier.

#### Example

```bash
curl https://api.anthropic.com/v1/messages/batches \
    -H 'Content-Type: application/json' \
    -H 'anthropic-version: 2026-10-21' \
    -H "Authorization: Bearer $ANTHROPIC_API_KEY" \
    -d '{
          "requests": [
            {
              "custom_id": "my-custom-id-1",
              "params": {
                "max_tokens": 1024,
                "messages": [
                  {
                    "content": "Hello, world",
                    "role": "user"
                  }
                ],
                "model": "claude-opus-5-5"
              }
            }
          ]
        }'
```

##### Response (200)

```json
{
  "id": "msgbatch_013Zva2CMHLNnXjNJJKqJ2EF",
  "archived_at": "2024-08-20T18:37:24.100435Z",
  "cancel_initiated_at": "2024-08-20T18:37:24.100435Z",
  "created_at": "2024-08-20T18:37:24.100435Z",
  "ended_at": "2024-08-20T18:37:24.100435Z",
  "expires_at": "2024-08-20T18:37:24.100435Z",
  "processing_status": "in_progress",
  "request_counts": {
    "canceled": 10,
    "errored": 30,
    "expired": 10,
    "processing": 100,
    "succeeded": 50
  },
  "results_url": "https://api.anthropic.com/v1/messages/batches/msgbatch_013Zva2CMHLNnXjNJJKqJ2EF/results",
  "type": "message_batch"
}
```

#### Example (Claude Platform on AWS)

```bash
curl https://aws-external-anthropic.$AWS_REGION.api.aws/v1/messages/batches \
    -H 'Content-Type: application/json' \
    -H 'anthropic-version: 2026-10-21' \
    --aws-sigv4 "aws:amz:$AWS_REGION:aws-external-anthropic" \
    --user "$AWS_ACCESS_KEY_ID:$AWS_SECRET_ACCESS_KEY" \
    -H "x-amz-security-token: $AWS_SESSION_TOKEN" \
    -H "anthropic-workspace-id: $ANTHROPIC_AWS_WORKSPACE_ID" \
    -d '{
          "requests": [
            {
              "custom_id": "my-custom-id-1",
              "params": {
                "max_tokens": 1024,
                "messages": [
                  {
                    "content": "Hello, world",
                    "role": "user"
                  }
                ],
                "model": "claude-opus-5-5"
              }
            }
          ]
        }'
```

#### Example (Google Cloud, Anthropic managed)

```bash
curl https://claude.googleapis.com/v1/projects/$ANTHROPIC_GOOGLE_CLOUD_PROJECT/locations/global/workspaces/$ANTHROPIC_GOOGLE_CLOUD_WORKSPACE_ID/invoke/v1/messages/batches \
    -H 'Content-Type: application/json' \
    -H 'anthropic-version: 2026-10-21' \
    -H "Authorization: Bearer $(gcloud auth application-default print-access-token)" \
    -d '{
          "requests": [
            {
              "custom_id": "my-custom-id-1",
              "params": {
                "max_tokens": 1024,
                "messages": [
                  {
                    "content": "Hello, world",
                    "role": "user"
                  }
                ],
                "model": "claude-opus-5-5"
              }
            }
          ]
        }'
```

### Retrieve a Message Batch

**GET** `/v1/messages/batches/{message_batch_id}`

This endpoint is idempotent and can be used to poll for Message Batch completion. To access the results of a Message Batch, make a request to the `results_url` field in the response.

Learn more about the Message Batches API in our [user guide](https://platform.claude.com/docs/en/build-with-claude/batch-processing?sdk=http)

#### Path parameters

- `message_batch_id: string`

  ID of the Message Batch.

#### Headers

- `"anthropic-version": optional string`

  The version of the Claude API you want to use.

  Read more about versioning and our version history [here](https://platform.claude.com/docs/en/api/versioning?sdk=http).

- `"anthropic-beta": optional array of AnthropicBeta`

  Optional header to specify the beta version(s) you want to use.

  - `string`

  - `"computer-use-2024-10-22"`

  - `"computer-use-2025-01-24"`

  - `"output-128k-2025-02-19"`

  - `"mcp-client-2025-04-04"`

  - `"mcp-client-2025-11-20"`

  - `"dev-full-thinking-2025-05-14"`

  - `"interleaved-thinking-2025-05-14"`

  - `"code-execution-2025-05-22"`

  - `"context-1m-2025-08-07"`

  - `"context-management-2025-06-27"`

  - `"model-context-window-exceeded-2025-08-26"`

  - `"fast-mode-2026-02-01"`

  - `"output-300k-2026-03-24"`

  - `"user-profiles-2026-03-24"`

  - `"user-profiles-2026-08-18"`

  - `"user-profiles-2026-09-04"`

  - `"advisor-tool-2026-03-01"`

  - `"managed-agents-2026-04-01"`

  - `"dreaming-2026-04-21"`

  - `"thinking-token-count-2026-05-13"`

  - `"server-side-fallback-2026-06-01"`

  - `"server-side-fallback-2026-07-01"`

  - `"fallback-credit-2026-06-01"`

  - `"fallback-credit-2026-07-01"`

  - `"agent-memory-2026-07-22"`

  - `"mid-conversation-tool-changes-2026-07-01"`

  - `"compact-2026-01-12"`

  - `"computer-use-2025-11-24"`

  - `"mcp-tunnels-2026-06-22"`

  - `"structured-outputs-2025-11-13"`

  - `"task-budgets-2026-03-13"`

  - `"thinking-display-updates-2026-08-18"`

  - `"mid-conversation-output-config-2026-07-01"`

  - `"thinking-binding-controls-2026-08-01"`

  - `"mid-conversation-system-clear-at-2026-08-21"`

  - `"compact-2026-09-04"`

  - `"inline-tools-2026-09-15"`

  - `"mcp-client-2026-09-15"`

  - `"ce-plugins-2026-09-01"`

  - `"spend-limit-reads-2026-09-26"`

  - `"telemetry-destinations-2026-08-11"`

  - `"webhooks-2026-10-07"`

  - `"admin-user-sign-out-2026-10-08"`

  - `"message-threads-2026-08-12"`

  - `"analytics-usage-cost-2026-08-24"`

  - `"experimental-claude-tag-2026-10-21"`

  - `"admin-ip-allowlist-2026-10-22"`

  - `"ce-claude-code-managed-settings-2026-10-06"`

  - `"ce-connectors-2026-09-16"`

  - `"ce-project-tags-2026-10-09"`

  - `"efs-2026-10-01"`

  - `"google-managed-data-controls-2026-09-01"`

  - `"mcp-client-2026-11-21"`

  - `"platform-efs-attestation-2026-11-05"`

  - `"resumption-2026-10-08"`

  - `"thinking-display-titles-2026-12-01"`

  - `"user-profiles-billing-2026-10-01"`

- `"anthropic-workspace-id": optional string`

  Optional header to select the Workspace for this request. The value is a Workspace ID (for example, `wrkspc_011CZkZaBF1tNoB5wlCeusgy`).

  Only needed for credentials that can act on more than one Workspace. A credential that belongs to a specific Workspace may omit it; if sent, it must match that Workspace.

#### Returns

- `BetaMessageBatch object`

  - `type: "message_batch"`

    Object type.

    For Message Batches, this is always `"message_batch"`.

    default: message_batch

  - `id: string`

    Unique object identifier.

    The format and length of IDs may change over time.

  - `archived_at: string or null`

    RFC 3339 datetime string representing the time at which the Message Batch was archived and its results became unavailable.

    format: date-time

  - `cancel_initiated_at: string or null`

    RFC 3339 datetime string representing the time at which cancellation was initiated for the Message Batch. Specified only if cancellation was initiated.

    format: date-time

  - `created_at: string`

    RFC 3339 datetime string representing the time at which the Message Batch was created.

    format: date-time

  - `ended_at: string or null`

    RFC 3339 datetime string representing the time at which processing for the Message Batch ended. Specified only once processing ends.

    Processing ends when every request in a Message Batch has either succeeded, errored, canceled, or expired.

    format: date-time

  - `expires_at: string`

    RFC 3339 datetime string representing the time at which the Message Batch will expire and end processing, which is 24 hours after creation.

    format: date-time

  - `processing_status: "in_progress" or "canceling" or "ended"`

    Processing status of the Message Batch.

    - `"in_progress"`

    - `"canceling"`

    - `"ended"`

  - `request_counts: BetaMessageBatchRequestCounts`

    Tallies requests within the Message Batch, categorized by their status.

    Requests start as `processing` and move to one of the other statuses only once processing of the entire batch ends. The sum of all values always matches the total number of requests in the batch.

    - `canceled: number`

      Number of requests in the Message Batch that have been canceled.

      This is zero until processing of the entire Message Batch has ended.

      default: 0

    - `errored: number`

      Number of requests in the Message Batch that encountered an error.

      This is zero until processing of the entire Message Batch has ended.

      default: 0

    - `expired: number`

      Number of requests in the Message Batch that have expired.

      This is zero until processing of the entire Message Batch has ended.

      default: 0

    - `processing: number`

      Number of requests in the Message Batch that are processing.

      default: 0

    - `succeeded: number`

      Number of requests in the Message Batch that have completed successfully.

      This is zero until processing of the entire Message Batch has ended.

      default: 0

  - `results_url: string or null`

    URL to a `.jsonl` file containing the results of the Message Batch requests. Specified only once processing ends.

    Results in the file are not guaranteed to be in the same order as requests. Use the `custom_id` field to match results to requests.

#### Errors

Any method can also return the general [HTTP errors](https://platform.claude.com/docs/en/api/errors?sdk=http).

Each code below is the value of `error.details.error_code` in the response body.

- `claude_code_key_creator_not_member` (HTTP status 400)

  The API key belongs to the Claude Code workspace, and the user who created it is no longer a member of the organization or of that workspace.

- `organization_on_hold` (HTTP status 400)

  Anthropic has disabled the organization for trust and safety reasons. An organization disabled for any other reason, such as billing, does not get this code. `appeal_url`, when present, is where the organization can appeal.

#### Example

```bash
curl https://api.anthropic.com/v1/messages/batches/$MESSAGE_BATCH_ID \
    -H 'anthropic-version: 2026-10-21' \
    -H "Authorization: Bearer $ANTHROPIC_API_KEY"
```

##### Response (200)

```json
{
  "id": "msgbatch_013Zva2CMHLNnXjNJJKqJ2EF",
  "archived_at": "2024-08-20T18:37:24.100435Z",
  "cancel_initiated_at": "2024-08-20T18:37:24.100435Z",
  "created_at": "2024-08-20T18:37:24.100435Z",
  "ended_at": "2024-08-20T18:37:24.100435Z",
  "expires_at": "2024-08-20T18:37:24.100435Z",
  "processing_status": "in_progress",
  "request_counts": {
    "canceled": 10,
    "errored": 30,
    "expired": 10,
    "processing": 100,
    "succeeded": 50
  },
  "results_url": "https://api.anthropic.com/v1/messages/batches/msgbatch_013Zva2CMHLNnXjNJJKqJ2EF/results",
  "type": "message_batch"
}
```

#### Example (Claude Platform on AWS)

```bash
curl https://aws-external-anthropic.$AWS_REGION.api.aws/v1/messages/batches/$MESSAGE_BATCH_ID \
    -H 'anthropic-version: 2026-10-21' \
    --aws-sigv4 "aws:amz:$AWS_REGION:aws-external-anthropic" \
    --user "$AWS_ACCESS_KEY_ID:$AWS_SECRET_ACCESS_KEY" \
    -H "x-amz-security-token: $AWS_SESSION_TOKEN" \
    -H "anthropic-workspace-id: $ANTHROPIC_AWS_WORKSPACE_ID"
```

#### Example (Google Cloud, Anthropic managed)

```bash
curl https://claude.googleapis.com/v1/projects/$ANTHROPIC_GOOGLE_CLOUD_PROJECT/locations/global/workspaces/$ANTHROPIC_GOOGLE_CLOUD_WORKSPACE_ID/invoke/v1/messages/batches/$MESSAGE_BATCH_ID \
    -H 'anthropic-version: 2026-10-21' \
    -H "Authorization: Bearer $(gcloud auth application-default print-access-token)"
```

### List Message Batches

**GET** `/v1/messages/batches`

List all Message Batches within a Workspace. Most recently created batches are returned first.

Learn more about the Message Batches API in our [user guide](https://platform.claude.com/docs/en/build-with-claude/batch-processing?sdk=http)

#### Query parameters

- `after_id: optional string`

  ID of the object to use as a cursor for pagination. When provided, returns the page of results immediately after this object.

- `before_id: optional string`

  ID of the object to use as a cursor for pagination. When provided, returns the page of results immediately before this object.

- `limit: optional number`

  Number of items to return per page.

  Defaults to `20`. Ranges from `1` to `1000`.

  default: 20, minimum: 1, maximum: 1000

#### Headers

- `"anthropic-version": optional string`

  The version of the Claude API you want to use.

  Read more about versioning and our version history [here](https://platform.claude.com/docs/en/api/versioning?sdk=http).

- `"anthropic-beta": optional array of AnthropicBeta`

  Optional header to specify the beta version(s) you want to use.

  - `string`

  - `"computer-use-2024-10-22"`

  - `"computer-use-2025-01-24"`

  - `"output-128k-2025-02-19"`

  - `"mcp-client-2025-04-04"`

  - `"mcp-client-2025-11-20"`

  - `"dev-full-thinking-2025-05-14"`

  - `"interleaved-thinking-2025-05-14"`

  - `"code-execution-2025-05-22"`

  - `"context-1m-2025-08-07"`

  - `"context-management-2025-06-27"`

  - `"model-context-window-exceeded-2025-08-26"`

  - `"fast-mode-2026-02-01"`

  - `"output-300k-2026-03-24"`

  - `"user-profiles-2026-03-24"`

  - `"user-profiles-2026-08-18"`

  - `"user-profiles-2026-09-04"`

  - `"advisor-tool-2026-03-01"`

  - `"managed-agents-2026-04-01"`

  - `"dreaming-2026-04-21"`

  - `"thinking-token-count-2026-05-13"`

  - `"server-side-fallback-2026-06-01"`

  - `"server-side-fallback-2026-07-01"`

  - `"fallback-credit-2026-06-01"`

  - `"fallback-credit-2026-07-01"`

  - `"agent-memory-2026-07-22"`

  - `"mid-conversation-tool-changes-2026-07-01"`

  - `"compact-2026-01-12"`

  - `"computer-use-2025-11-24"`

  - `"mcp-tunnels-2026-06-22"`

  - `"structured-outputs-2025-11-13"`

  - `"task-budgets-2026-03-13"`

  - `"thinking-display-updates-2026-08-18"`

  - `"mid-conversation-output-config-2026-07-01"`

  - `"thinking-binding-controls-2026-08-01"`

  - `"mid-conversation-system-clear-at-2026-08-21"`

  - `"compact-2026-09-04"`

  - `"inline-tools-2026-09-15"`

  - `"mcp-client-2026-09-15"`

  - `"ce-plugins-2026-09-01"`

  - `"spend-limit-reads-2026-09-26"`

  - `"telemetry-destinations-2026-08-11"`

  - `"webhooks-2026-10-07"`

  - `"admin-user-sign-out-2026-10-08"`

  - `"message-threads-2026-08-12"`

  - `"analytics-usage-cost-2026-08-24"`

  - `"experimental-claude-tag-2026-10-21"`

  - `"admin-ip-allowlist-2026-10-22"`

  - `"ce-claude-code-managed-settings-2026-10-06"`

  - `"ce-connectors-2026-09-16"`

  - `"ce-project-tags-2026-10-09"`

  - `"efs-2026-10-01"`

  - `"google-managed-data-controls-2026-09-01"`

  - `"mcp-client-2026-11-21"`

  - `"platform-efs-attestation-2026-11-05"`

  - `"resumption-2026-10-08"`

  - `"thinking-display-titles-2026-12-01"`

  - `"user-profiles-billing-2026-10-01"`

- `"anthropic-workspace-id": optional string`

  Optional header to select the Workspace for this request. The value is a Workspace ID (for example, `wrkspc_011CZkZaBF1tNoB5wlCeusgy`).

  Only needed for credentials that can act on more than one Workspace. A credential that belongs to a specific Workspace may omit it; if sent, it must match that Workspace.

#### Returns

- `data: array of BetaMessageBatch`

  - `type: "message_batch"`

    Object type.

    For Message Batches, this is always `"message_batch"`.

    default: message_batch

  - `id: string`

    Unique object identifier.

    The format and length of IDs may change over time.

  - `archived_at: string or null`

    RFC 3339 datetime string representing the time at which the Message Batch was archived and its results became unavailable.

    format: date-time

  - `cancel_initiated_at: string or null`

    RFC 3339 datetime string representing the time at which cancellation was initiated for the Message Batch. Specified only if cancellation was initiated.

    format: date-time

  - `created_at: string`

    RFC 3339 datetime string representing the time at which the Message Batch was created.

    format: date-time

  - `ended_at: string or null`

    RFC 3339 datetime string representing the time at which processing for the Message Batch ended. Specified only once processing ends.

    Processing ends when every request in a Message Batch has either succeeded, errored, canceled, or expired.

    format: date-time

  - `expires_at: string`

    RFC 3339 datetime string representing the time at which the Message Batch will expire and end processing, which is 24 hours after creation.

    format: date-time

  - `processing_status: "in_progress" or "canceling" or "ended"`

    Processing status of the Message Batch.

    - `"in_progress"`

    - `"canceling"`

    - `"ended"`

  - `request_counts: BetaMessageBatchRequestCounts`

    Tallies requests within the Message Batch, categorized by their status.

    Requests start as `processing` and move to one of the other statuses only once processing of the entire batch ends. The sum of all values always matches the total number of requests in the batch.

    - `canceled: number`

      Number of requests in the Message Batch that have been canceled.

      This is zero until processing of the entire Message Batch has ended.

      default: 0

    - `errored: number`

      Number of requests in the Message Batch that encountered an error.

      This is zero until processing of the entire Message Batch has ended.

      default: 0

    - `expired: number`

      Number of requests in the Message Batch that have expired.

      This is zero until processing of the entire Message Batch has ended.

      default: 0

    - `processing: number`

      Number of requests in the Message Batch that are processing.

      default: 0

    - `succeeded: number`

      Number of requests in the Message Batch that have completed successfully.

      This is zero until processing of the entire Message Batch has ended.

      default: 0

  - `results_url: string or null`

    URL to a `.jsonl` file containing the results of the Message Batch requests. Specified only once processing ends.

    Results in the file are not guaranteed to be in the same order as requests. Use the `custom_id` field to match results to requests.

- `first_id: string or null`

  First ID in the `data` list. Can be used as the `before_id` for the previous page.

- `has_more: boolean`

  Indicates if there are more results in the requested page direction.

- `last_id: string or null`

  Last ID in the `data` list. Can be used as the `after_id` for the next page.

#### Errors

Any method can also return the general [HTTP errors](https://platform.claude.com/docs/en/api/errors?sdk=http).

Each code below is the value of `error.details.error_code` in the response body.

- `claude_code_key_creator_not_member` (HTTP status 400)

  The API key belongs to the Claude Code workspace, and the user who created it is no longer a member of the organization or of that workspace.

- `organization_on_hold` (HTTP status 400)

  Anthropic has disabled the organization for trust and safety reasons. An organization disabled for any other reason, such as billing, does not get this code. `appeal_url`, when present, is where the organization can appeal.

#### Example

```bash
curl https://api.anthropic.com/v1/messages/batches \
    -H 'anthropic-version: 2026-10-21' \
    -H "Authorization: Bearer $ANTHROPIC_API_KEY"
```

##### Response (200)

```json
{
  "data": [
    {
      "id": "msgbatch_013Zva2CMHLNnXjNJJKqJ2EF",
      "archived_at": "2024-08-20T18:37:24.100435Z",
      "cancel_initiated_at": "2024-08-20T18:37:24.100435Z",
      "created_at": "2024-08-20T18:37:24.100435Z",
      "ended_at": "2024-08-20T18:37:24.100435Z",
      "expires_at": "2024-08-20T18:37:24.100435Z",
      "processing_status": "in_progress",
      "request_counts": {
        "canceled": 10,
        "errored": 30,
        "expired": 10,
        "processing": 100,
        "succeeded": 50
      },
      "results_url": "https://api.anthropic.com/v1/messages/batches/msgbatch_013Zva2CMHLNnXjNJJKqJ2EF/results",
      "type": "message_batch"
    }
  ],
  "first_id": "first_id",
  "has_more": true,
  "last_id": "last_id"
}
```

#### Example (Claude Platform on AWS)

```bash
curl https://aws-external-anthropic.$AWS_REGION.api.aws/v1/messages/batches \
    -H 'anthropic-version: 2026-10-21' \
    --aws-sigv4 "aws:amz:$AWS_REGION:aws-external-anthropic" \
    --user "$AWS_ACCESS_KEY_ID:$AWS_SECRET_ACCESS_KEY" \
    -H "x-amz-security-token: $AWS_SESSION_TOKEN" \
    -H "anthropic-workspace-id: $ANTHROPIC_AWS_WORKSPACE_ID"
```

#### Example (Google Cloud, Anthropic managed)

```bash
curl https://claude.googleapis.com/v1/projects/$ANTHROPIC_GOOGLE_CLOUD_PROJECT/locations/global/workspaces/$ANTHROPIC_GOOGLE_CLOUD_WORKSPACE_ID/invoke/v1/messages/batches \
    -H 'anthropic-version: 2026-10-21' \
    -H "Authorization: Bearer $(gcloud auth application-default print-access-token)"
```

### Cancel a Message Batch

**POST** `/v1/messages/batches/{message_batch_id}/cancel`

Batches may be canceled any time before processing ends. Once cancellation is initiated, the batch enters a `canceling` state, at which time the system may complete any in-progress, non-interruptible requests before finalizing cancellation.

The number of canceled requests is specified in `request_counts`. To determine which requests were canceled, check the individual results within the batch. Note that cancellation may not result in any canceled requests if they were non-interruptible.

Learn more about the Message Batches API in our [user guide](https://platform.claude.com/docs/en/build-with-claude/batch-processing?sdk=http)

#### Path parameters

- `message_batch_id: string`

  ID of the Message Batch.

#### Headers

- `"anthropic-version": optional string`

  The version of the Claude API you want to use.

  Read more about versioning and our version history [here](https://platform.claude.com/docs/en/api/versioning?sdk=http).

- `"anthropic-beta": optional array of AnthropicBeta`

  Optional header to specify the beta version(s) you want to use.

  - `string`

  - `"computer-use-2024-10-22"`

  - `"computer-use-2025-01-24"`

  - `"output-128k-2025-02-19"`

  - `"mcp-client-2025-04-04"`

  - `"mcp-client-2025-11-20"`

  - `"dev-full-thinking-2025-05-14"`

  - `"interleaved-thinking-2025-05-14"`

  - `"code-execution-2025-05-22"`

  - `"context-1m-2025-08-07"`

  - `"context-management-2025-06-27"`

  - `"model-context-window-exceeded-2025-08-26"`

  - `"fast-mode-2026-02-01"`

  - `"output-300k-2026-03-24"`

  - `"user-profiles-2026-03-24"`

  - `"user-profiles-2026-08-18"`

  - `"user-profiles-2026-09-04"`

  - `"advisor-tool-2026-03-01"`

  - `"managed-agents-2026-04-01"`

  - `"dreaming-2026-04-21"`

  - `"thinking-token-count-2026-05-13"`

  - `"server-side-fallback-2026-06-01"`

  - `"server-side-fallback-2026-07-01"`

  - `"fallback-credit-2026-06-01"`

  - `"fallback-credit-2026-07-01"`

  - `"agent-memory-2026-07-22"`

  - `"mid-conversation-tool-changes-2026-07-01"`

  - `"compact-2026-01-12"`

  - `"computer-use-2025-11-24"`

  - `"mcp-tunnels-2026-06-22"`

  - `"structured-outputs-2025-11-13"`

  - `"task-budgets-2026-03-13"`

  - `"thinking-display-updates-2026-08-18"`

  - `"mid-conversation-output-config-2026-07-01"`

  - `"thinking-binding-controls-2026-08-01"`

  - `"mid-conversation-system-clear-at-2026-08-21"`

  - `"compact-2026-09-04"`

  - `"inline-tools-2026-09-15"`

  - `"mcp-client-2026-09-15"`

  - `"ce-plugins-2026-09-01"`

  - `"spend-limit-reads-2026-09-26"`

  - `"telemetry-destinations-2026-08-11"`

  - `"webhooks-2026-10-07"`

  - `"admin-user-sign-out-2026-10-08"`

  - `"message-threads-2026-08-12"`

  - `"analytics-usage-cost-2026-08-24"`

  - `"experimental-claude-tag-2026-10-21"`

  - `"admin-ip-allowlist-2026-10-22"`

  - `"ce-claude-code-managed-settings-2026-10-06"`

  - `"ce-connectors-2026-09-16"`

  - `"ce-project-tags-2026-10-09"`

  - `"efs-2026-10-01"`

  - `"google-managed-data-controls-2026-09-01"`

  - `"mcp-client-2026-11-21"`

  - `"platform-efs-attestation-2026-11-05"`

  - `"resumption-2026-10-08"`

  - `"thinking-display-titles-2026-12-01"`

  - `"user-profiles-billing-2026-10-01"`

- `"anthropic-workspace-id": optional string`

  Optional header to select the Workspace for this request. The value is a Workspace ID (for example, `wrkspc_011CZkZaBF1tNoB5wlCeusgy`).

  Only needed for credentials that can act on more than one Workspace. A credential that belongs to a specific Workspace may omit it; if sent, it must match that Workspace.

#### Returns

- `BetaMessageBatch object`

  - `type: "message_batch"`

    Object type.

    For Message Batches, this is always `"message_batch"`.

    default: message_batch

  - `id: string`

    Unique object identifier.

    The format and length of IDs may change over time.

  - `archived_at: string or null`

    RFC 3339 datetime string representing the time at which the Message Batch was archived and its results became unavailable.

    format: date-time

  - `cancel_initiated_at: string or null`

    RFC 3339 datetime string representing the time at which cancellation was initiated for the Message Batch. Specified only if cancellation was initiated.

    format: date-time

  - `created_at: string`

    RFC 3339 datetime string representing the time at which the Message Batch was created.

    format: date-time

  - `ended_at: string or null`

    RFC 3339 datetime string representing the time at which processing for the Message Batch ended. Specified only once processing ends.

    Processing ends when every request in a Message Batch has either succeeded, errored, canceled, or expired.

    format: date-time

  - `expires_at: string`

    RFC 3339 datetime string representing the time at which the Message Batch will expire and end processing, which is 24 hours after creation.

    format: date-time

  - `processing_status: "in_progress" or "canceling" or "ended"`

    Processing status of the Message Batch.

    - `"in_progress"`

    - `"canceling"`

    - `"ended"`

  - `request_counts: BetaMessageBatchRequestCounts`

    Tallies requests within the Message Batch, categorized by their status.

    Requests start as `processing` and move to one of the other statuses only once processing of the entire batch ends. The sum of all values always matches the total number of requests in the batch.

    - `canceled: number`

      Number of requests in the Message Batch that have been canceled.

      This is zero until processing of the entire Message Batch has ended.

      default: 0

    - `errored: number`

      Number of requests in the Message Batch that encountered an error.

      This is zero until processing of the entire Message Batch has ended.

      default: 0

    - `expired: number`

      Number of requests in the Message Batch that have expired.

      This is zero until processing of the entire Message Batch has ended.

      default: 0

    - `processing: number`

      Number of requests in the Message Batch that are processing.

      default: 0

    - `succeeded: number`

      Number of requests in the Message Batch that have completed successfully.

      This is zero until processing of the entire Message Batch has ended.

      default: 0

  - `results_url: string or null`

    URL to a `.jsonl` file containing the results of the Message Batch requests. Specified only once processing ends.

    Results in the file are not guaranteed to be in the same order as requests. Use the `custom_id` field to match results to requests.

#### Errors

Any method can also return the general [HTTP errors](https://platform.claude.com/docs/en/api/errors?sdk=http).

Each code below is the value of `error.details.error_code` in the response body.

- `claude_code_key_creator_not_member` (HTTP status 400)

  The API key belongs to the Claude Code workspace, and the user who created it is no longer a member of the organization or of that workspace.

- `organization_on_hold` (HTTP status 400)

  Anthropic has disabled the organization for trust and safety reasons. An organization disabled for any other reason, such as billing, does not get this code. `appeal_url`, when present, is where the organization can appeal.

#### Example

```bash
curl https://api.anthropic.com/v1/messages/batches/$MESSAGE_BATCH_ID/cancel \
    -X POST \
    -H 'Content-Length: 0' \
    -H 'anthropic-version: 2026-10-21' \
    -H "Authorization: Bearer $ANTHROPIC_API_KEY"
```

##### Response (200)

```json
{
  "id": "msgbatch_013Zva2CMHLNnXjNJJKqJ2EF",
  "archived_at": "2024-08-20T18:37:24.100435Z",
  "cancel_initiated_at": "2024-08-20T18:37:24.100435Z",
  "created_at": "2024-08-20T18:37:24.100435Z",
  "ended_at": "2024-08-20T18:37:24.100435Z",
  "expires_at": "2024-08-20T18:37:24.100435Z",
  "processing_status": "in_progress",
  "request_counts": {
    "canceled": 10,
    "errored": 30,
    "expired": 10,
    "processing": 100,
    "succeeded": 50
  },
  "results_url": "https://api.anthropic.com/v1/messages/batches/msgbatch_013Zva2CMHLNnXjNJJKqJ2EF/results",
  "type": "message_batch"
}
```

#### Example (Claude Platform on AWS)

```bash
curl https://aws-external-anthropic.$AWS_REGION.api.aws/v1/messages/batches/$MESSAGE_BATCH_ID/cancel \
    -X POST \
    -H 'anthropic-version: 2026-10-21' \
    --aws-sigv4 "aws:amz:$AWS_REGION:aws-external-anthropic" \
    --user "$AWS_ACCESS_KEY_ID:$AWS_SECRET_ACCESS_KEY" \
    -H "x-amz-security-token: $AWS_SESSION_TOKEN" \
    -H "anthropic-workspace-id: $ANTHROPIC_AWS_WORKSPACE_ID"
```

#### Example (Google Cloud, Anthropic managed)

```bash
curl https://claude.googleapis.com/v1/projects/$ANTHROPIC_GOOGLE_CLOUD_PROJECT/locations/global/workspaces/$ANTHROPIC_GOOGLE_CLOUD_WORKSPACE_ID/invoke/v1/messages/batches/$MESSAGE_BATCH_ID/cancel \
    -X POST \
    -H 'Content-Length: 0' \
    -H 'anthropic-version: 2026-10-21' \
    -H "Authorization: Bearer $(gcloud auth application-default print-access-token)"
```

### Delete a Message Batch

**DELETE** `/v1/messages/batches/{message_batch_id}`

Delete a Message Batch.

Message Batches can only be deleted once they've finished processing. If you'd like to delete an in-progress batch, you must first cancel it.

Learn more about the Message Batches API in our [user guide](https://platform.claude.com/docs/en/build-with-claude/batch-processing?sdk=http)

#### Path parameters

- `message_batch_id: string`

  ID of the Message Batch.

#### Headers

- `"anthropic-version": optional string`

  The version of the Claude API you want to use.

  Read more about versioning and our version history [here](https://platform.claude.com/docs/en/api/versioning?sdk=http).

- `"anthropic-beta": optional array of AnthropicBeta`

  Optional header to specify the beta version(s) you want to use.

  - `string`

  - `"computer-use-2024-10-22"`

  - `"computer-use-2025-01-24"`

  - `"output-128k-2025-02-19"`

  - `"mcp-client-2025-04-04"`

  - `"mcp-client-2025-11-20"`

  - `"dev-full-thinking-2025-05-14"`

  - `"interleaved-thinking-2025-05-14"`

  - `"code-execution-2025-05-22"`

  - `"context-1m-2025-08-07"`

  - `"context-management-2025-06-27"`

  - `"model-context-window-exceeded-2025-08-26"`

  - `"fast-mode-2026-02-01"`

  - `"output-300k-2026-03-24"`

  - `"user-profiles-2026-03-24"`

  - `"user-profiles-2026-08-18"`

  - `"user-profiles-2026-09-04"`

  - `"advisor-tool-2026-03-01"`

  - `"managed-agents-2026-04-01"`

  - `"dreaming-2026-04-21"`

  - `"thinking-token-count-2026-05-13"`

  - `"server-side-fallback-2026-06-01"`

  - `"server-side-fallback-2026-07-01"`

  - `"fallback-credit-2026-06-01"`

  - `"fallback-credit-2026-07-01"`

  - `"agent-memory-2026-07-22"`

  - `"mid-conversation-tool-changes-2026-07-01"`

  - `"compact-2026-01-12"`

  - `"computer-use-2025-11-24"`

  - `"mcp-tunnels-2026-06-22"`

  - `"structured-outputs-2025-11-13"`

  - `"task-budgets-2026-03-13"`

  - `"thinking-display-updates-2026-08-18"`

  - `"mid-conversation-output-config-2026-07-01"`

  - `"thinking-binding-controls-2026-08-01"`

  - `"mid-conversation-system-clear-at-2026-08-21"`

  - `"compact-2026-09-04"`

  - `"inline-tools-2026-09-15"`

  - `"mcp-client-2026-09-15"`

  - `"ce-plugins-2026-09-01"`

  - `"spend-limit-reads-2026-09-26"`

  - `"telemetry-destinations-2026-08-11"`

  - `"webhooks-2026-10-07"`

  - `"admin-user-sign-out-2026-10-08"`

  - `"message-threads-2026-08-12"`

  - `"analytics-usage-cost-2026-08-24"`

  - `"experimental-claude-tag-2026-10-21"`

  - `"admin-ip-allowlist-2026-10-22"`

  - `"ce-claude-code-managed-settings-2026-10-06"`

  - `"ce-connectors-2026-09-16"`

  - `"ce-project-tags-2026-10-09"`

  - `"efs-2026-10-01"`

  - `"google-managed-data-controls-2026-09-01"`

  - `"mcp-client-2026-11-21"`

  - `"platform-efs-attestation-2026-11-05"`

  - `"resumption-2026-10-08"`

  - `"thinking-display-titles-2026-12-01"`

  - `"user-profiles-billing-2026-10-01"`

- `"anthropic-workspace-id": optional string`

  Optional header to select the Workspace for this request. The value is a Workspace ID (for example, `wrkspc_011CZkZaBF1tNoB5wlCeusgy`).

  Only needed for credentials that can act on more than one Workspace. A credential that belongs to a specific Workspace may omit it; if sent, it must match that Workspace.

#### Returns

- `BetaDeletedMessageBatch object`

  - `type: "message_batch_deleted"`

    Deleted object type.

    For Message Batches, this is always `"message_batch_deleted"`.

    default: message_batch_deleted

  - `message_batch_id: string`

    ID of the Message Batch.

  - `id: string`

    **Deprecated**: Use `message_batch_id` instead; `id` always has the same value.

    ID of the Message Batch.

#### Errors

Any method can also return the general [HTTP errors](https://platform.claude.com/docs/en/api/errors?sdk=http).

Each code below is the value of `error.details.error_code` in the response body.

- `claude_code_key_creator_not_member` (HTTP status 400)

  The API key belongs to the Claude Code workspace, and the user who created it is no longer a member of the organization or of that workspace.

- `organization_on_hold` (HTTP status 400)

  Anthropic has disabled the organization for trust and safety reasons. An organization disabled for any other reason, such as billing, does not get this code. `appeal_url`, when present, is where the organization can appeal.

#### Example

```bash
curl https://api.anthropic.com/v1/messages/batches/$MESSAGE_BATCH_ID \
    -X DELETE \
    -H 'anthropic-version: 2026-10-21' \
    -H "Authorization: Bearer $ANTHROPIC_API_KEY"
```

##### Response (200)

```json
{
  "id": "msgbatch_013Zva2CMHLNnXjNJJKqJ2EF",
  "message_batch_id": "msgbatch_013Zva2CMHLNnXjNJJKqJ2EF",
  "type": "message_batch_deleted"
}
```

#### Example (Claude Platform on AWS)

```bash
curl https://aws-external-anthropic.$AWS_REGION.api.aws/v1/messages/batches/$MESSAGE_BATCH_ID \
    -X DELETE \
    -H 'anthropic-version: 2026-10-21' \
    --aws-sigv4 "aws:amz:$AWS_REGION:aws-external-anthropic" \
    --user "$AWS_ACCESS_KEY_ID:$AWS_SECRET_ACCESS_KEY" \
    -H "x-amz-security-token: $AWS_SESSION_TOKEN" \
    -H "anthropic-workspace-id: $ANTHROPIC_AWS_WORKSPACE_ID"
```

#### Example (Google Cloud, Anthropic managed)

```bash
curl https://claude.googleapis.com/v1/projects/$ANTHROPIC_GOOGLE_CLOUD_PROJECT/locations/global/workspaces/$ANTHROPIC_GOOGLE_CLOUD_WORKSPACE_ID/invoke/v1/messages/batches/$MESSAGE_BATCH_ID \
    -X DELETE \
    -H 'anthropic-version: 2026-10-21' \
    -H "Authorization: Bearer $(gcloud auth application-default print-access-token)"
```

### Retrieve Message Batch results

**GET** `/v1/messages/batches/{message_batch_id}/results`

Streams the results of a Message Batch as a `.jsonl` file.

Each line in the file is a JSON object containing the result of a single request in the Message Batch. Results are not guaranteed to be in the same order as requests. Use the `custom_id` field to match results to requests.

Learn more about the Message Batches API in our [user guide](https://platform.claude.com/docs/en/build-with-claude/batch-processing?sdk=http)

#### Path parameters

- `message_batch_id: string`

  ID of the Message Batch.

#### Headers

- `"anthropic-version": optional string`

  The version of the Claude API you want to use.

  Read more about versioning and our version history [here](https://platform.claude.com/docs/en/api/versioning?sdk=http).

- `"anthropic-beta": optional array of AnthropicBeta`

  Optional header to specify the beta version(s) you want to use.

  - `string`

  - `"computer-use-2024-10-22"`

  - `"computer-use-2025-01-24"`

  - `"output-128k-2025-02-19"`

  - `"mcp-client-2025-04-04"`

  - `"mcp-client-2025-11-20"`

  - `"dev-full-thinking-2025-05-14"`

  - `"interleaved-thinking-2025-05-14"`

  - `"code-execution-2025-05-22"`

  - `"context-1m-2025-08-07"`

  - `"context-management-2025-06-27"`

  - `"model-context-window-exceeded-2025-08-26"`

  - `"fast-mode-2026-02-01"`

  - `"output-300k-2026-03-24"`

  - `"user-profiles-2026-03-24"`

  - `"user-profiles-2026-08-18"`

  - `"user-profiles-2026-09-04"`

  - `"advisor-tool-2026-03-01"`

  - `"managed-agents-2026-04-01"`

  - `"dreaming-2026-04-21"`

  - `"thinking-token-count-2026-05-13"`

  - `"server-side-fallback-2026-06-01"`

  - `"server-side-fallback-2026-07-01"`

  - `"fallback-credit-2026-06-01"`

  - `"fallback-credit-2026-07-01"`

  - `"agent-memory-2026-07-22"`

  - `"mid-conversation-tool-changes-2026-07-01"`

  - `"compact-2026-01-12"`

  - `"computer-use-2025-11-24"`

  - `"mcp-tunnels-2026-06-22"`

  - `"structured-outputs-2025-11-13"`

  - `"task-budgets-2026-03-13"`

  - `"thinking-display-updates-2026-08-18"`

  - `"mid-conversation-output-config-2026-07-01"`

  - `"thinking-binding-controls-2026-08-01"`

  - `"mid-conversation-system-clear-at-2026-08-21"`

  - `"compact-2026-09-04"`

  - `"inline-tools-2026-09-15"`

  - `"mcp-client-2026-09-15"`

  - `"ce-plugins-2026-09-01"`

  - `"spend-limit-reads-2026-09-26"`

  - `"telemetry-destinations-2026-08-11"`

  - `"webhooks-2026-10-07"`

  - `"admin-user-sign-out-2026-10-08"`

  - `"message-threads-2026-08-12"`

  - `"analytics-usage-cost-2026-08-24"`

  - `"experimental-claude-tag-2026-10-21"`

  - `"admin-ip-allowlist-2026-10-22"`

  - `"ce-claude-code-managed-settings-2026-10-06"`

  - `"ce-connectors-2026-09-16"`

  - `"ce-project-tags-2026-10-09"`

  - `"efs-2026-10-01"`

  - `"google-managed-data-controls-2026-09-01"`

  - `"mcp-client-2026-11-21"`

  - `"platform-efs-attestation-2026-11-05"`

  - `"resumption-2026-10-08"`

  - `"thinking-display-titles-2026-12-01"`

  - `"user-profiles-billing-2026-10-01"`

- `"anthropic-workspace-id": optional string`

  Optional header to select the Workspace for this request. The value is a Workspace ID (for example, `wrkspc_011CZkZaBF1tNoB5wlCeusgy`).

  Only needed for credentials that can act on more than one Workspace. A credential that belongs to a specific Workspace may omit it; if sent, it must match that Workspace.

#### Returns

- `BetaMessageBatchIndividualResponse object`

  This is a single line in the response `.jsonl` file and does not represent the response as a whole.

  - `custom_id: string`

    Developer-provided ID created for each request in a Message Batch. Useful for matching results to requests, as results may be given out of request order.

    Must be unique for each request within the Message Batch.

  - `result: BetaMessageBatchResult`

    Processing result for this request.

    Contains a Message output if processing was successful, an error response if processing failed, or the reason why processing was not attempted, such as cancellation or expiration.

    - `BetaMessageBatchSucceededResult object`

      - `type: "succeeded"`

        default: succeeded

      - `message: BetaMessage`

        - `type: "message"`

          Object type.

          For Messages, this is always `"message"`.

          default: message

        - `id: string`

          Unique object identifier.

          The format and length of IDs may change over time.

        - `container: BetaContainer or null`

          Information about the container used in this request.

          This will be non-null if a container tool (e.g. code execution) was used.

          - `id: string`

            Identifier for the container used in this request

          - `expires_at: string`

            The time at which the container will expire.

            format: date-time

          - `skills: array of BetaContainerSkill or null`

            Skills loaded in the container

            - `type: "anthropic" or "custom"`

              Type of skill - either 'anthropic' (built-in) or 'custom' (user-defined)

              - `"anthropic"`

              - `"custom"`

            - `skill_id: string`

              Skill ID

              minLength: 1, maxLength: 64

            - `version: string`

              The resolved version: a skill version ID for custom skills.

              minLength: 1, maxLength: 64

        - `content: array of BetaContentBlock`

          Content generated by the model.

          This is an array of content blocks, each of which has a `type` that determines its shape.

          Example:

          ```json
          [{"type": "text", "text": "Hi, I'm Claude."}]
          ```

          If the request input `messages` ended with an `assistant` turn, then the response `content` will continue directly from that last turn. You can use this to constrain the model's output.

          For example, if the input `messages` were:

          ```json
          [
            {"role": "user", "content": "What's the Greek name for Sun? (A) Sol (B) Helios (C) Sun"},
            {"role": "assistant", "content": "The best answer is ("}
          ]
          ```

          Then the response `content` might be:

          ```json
          [{"type": "text", "text": "B)"}]
          ```

          - `BetaTextBlock object`

            - `type: "text"`

              default: text

            - `citations: array of BetaTextCitation or null`

              Citations supporting the text block.

              The type of citation returned will depend on the type of document being cited. Citing a PDF results in `page_location`, plain text results in `char_location`, and content document results in `content_block_location`.

              - `BetaCitationCharLocation object`

                - `type: "char_location"`

                  default: char_location

                - `cited_text: string`

                - `document_index: number`

                  minimum: 0

                - `document_title: string or null`

                - `end_char_index: number`

                - `file_id: string or null`

                - `start_char_index: number`

                  minimum: 0

              - `BetaCitationPageLocation object`

                - `type: "page_location"`

                  default: page_location

                - `cited_text: string`

                - `document_index: number`

                  minimum: 0

                - `document_title: string or null`

                - `end_page_number: number`

                - `file_id: string or null`

                - `start_page_number: number`

                  minimum: 1

              - `BetaCitationContentBlockLocation object`

                - `type: "content_block_location"`

                  default: content_block_location

                - `cited_text: string`

                  The full text of the cited block range, concatenated.

                  Always equals the contents of `content[start_block_index:end_block_index]` joined together. The text block is the minimal citable unit; this field is never a substring of a single block. Not counted toward output tokens, and not counted toward input tokens when sent back in subsequent turns.

                - `document_index: number`

                  minimum: 0

                - `document_title: string or null`

                - `end_block_index: number`

                  Exclusive 0-based end index of the cited block range in the source's `content` array.

                  Always greater than `start_block_index`; a single-block citation has `end_block_index = start_block_index + 1`.

                - `file_id: string or null`

                - `start_block_index: number`

                  0-based index of the first cited block in the source's `content` array.

                  minimum: 0

              - `BetaCitationsWebSearchResultLocation object`

                - `type: "web_search_result_location"`

                  default: web_search_result_location

                - `cited_text: string`

                - `encrypted_index: string`

                - `title: string or null`

                  maxLength: 512

                - `url: string`

              - `BetaCitationSearchResultLocation object`

                - `type: "search_result_location"`

                  default: search_result_location

                - `cited_text: string`

                  The full text of the cited block range, concatenated.

                  Always equals the contents of `content[start_block_index:end_block_index]` joined together. The text block is the minimal citable unit; this field is never a substring of a single block. Not counted toward output tokens, and not counted toward input tokens when sent back in subsequent turns.

                - `end_block_index: number`

                  Exclusive 0-based end index of the cited block range in the source's `content` array.

                  Always greater than `start_block_index`; a single-block citation has `end_block_index = start_block_index + 1`.

                - `search_result_index: number`

                  0-based index of the cited search result among all `search_result` content blocks in the request, in the order they appear across messages and tool results.

                  Counted separately from `document_index`; server-side web search results are not included in this count.

                  minimum: 0

                - `source: string`

                - `start_block_index: number`

                  0-based index of the first cited block in the source's `content` array.

                  minimum: 0

                - `title: string or null`

            - `text: string`

          - `BetaThinkingBlock object`

            - `type: "thinking"`

              default: thinking

            - `signature: string`

              A value used to verify that this thinking block was generated by Claude when it is passed back to the API.

              This is an opaque field and should not be interpreted or parsed. When passing thinking blocks back to the API (required when using tools with extended thinking), pass them back exactly as received, with this field intact.

              See [extended thinking](https://platform.claude.com/docs/en/build-with-claude/extended-thinking?sdk=http) for details.

            - `thinking: string`

              The text of Claude's thinking process for this block.

          - `BetaRedactedThinkingBlock object`

            - `type: "redacted_thinking"`

              default: redacted_thinking

            - `data: string`

              The contents of this redacted thinking block, returned when portions of the model's thinking were safety-redacted. This field is opaque and encrypted, with no readable content.

              Pass `redacted_thinking` blocks back to the API unchanged when continuing a multi-turn conversation.

              See [extended thinking](https://platform.claude.com/docs/en/build-with-claude/extended-thinking?sdk=http#redacted-thinking-blocks) for details.

          - `BetaToolUseBlock object`

            - `type: "tool_use"`

              default: tool_use

            - `id: string`

              pattern: ^[a-zA-Z0-9_-]+$

            - `input: map[unknown]`

            - `name: string`

              minLength: 1

            - `caller: optional BetaDirectCaller or BetaServerToolCaller or BetaServerToolCaller20260120`

              - `BetaDirectCaller object`

                Tool invocation directly from the model.

                - `type: "direct"`

              - `BetaServerToolCaller object`

                Tool invocation generated by a server-side tool.

                - `type: "code_execution_20250825"`

                - `tool_id: string`

                  pattern: ^srvtoolu_[a-zA-Z0-9_]+$

              - `BetaServerToolCaller20260120 object`

                - `type: "code_execution_20260120"`

                - `tool_id: string`

                  pattern: ^srvtoolu_[a-zA-Z0-9_]+$

            - `toolset_name: optional string or null`

              For a toolset member tool_use, the toolset family.

              minLength: 1, maxLength: 64, pattern: ^[a-zA-Z0-9_-]+$

          - `BetaServerToolUseBlock object`

            - `type: "server_tool_use"`

              default: server_tool_use

            - `id: string`

              pattern: ^srvtoolu_[a-zA-Z0-9_]+$

            - `input: map[unknown]`

            - `name: "advisor" or "web_search" or "web_fetch" or 5 more`

              - `"advisor"`

              - `"web_search"`

              - `"web_fetch"`

              - `"code_execution"`

              - `"bash_code_execution"`

              - `"text_editor_code_execution"`

              - `"tool_search_tool_regex"`

              - `"tool_search_tool_bm25"`

            - `caller: optional BetaDirectCaller or BetaServerToolCaller or BetaServerToolCaller20260120`

              - `BetaDirectCaller object`

                Tool invocation directly from the model.

              - `BetaServerToolCaller object`

                Tool invocation generated by a server-side tool.

              - `BetaServerToolCaller20260120 object`

          - `BetaWebSearchToolResultBlock object`

            - `type: "web_search_tool_result"`

              default: web_search_tool_result

            - `content: BetaWebSearchToolResultBlockContent`

              - `BetaWebSearchToolResultErrorObject object`

                - `type: "web_search_tool_result_error"`

                  default: web_search_tool_result_error

                - `error_code: BetaWebSearchToolResultErrorCode`

                  - `"invalid_tool_input"`

                  - `"unavailable"`

                  - `"max_uses_exceeded"`

                  - `"too_many_requests"`

                  - `"query_too_long"`

                  - `"request_too_large"`

              - `array of BetaWebSearchResultBlock`

                - `type: "web_search_result"`

                  default: web_search_result

                - `encrypted_content: string`

                - `page_age: string or null`

                - `title: string`

                - `url: string`

            - `tool_use_id: string`

              pattern: ^srvtoolu_[a-zA-Z0-9_]+$

            - `caller: optional BetaDirectCaller or BetaServerToolCaller or BetaServerToolCaller20260120`

              - `BetaDirectCaller object`

                Tool invocation directly from the model.

              - `BetaServerToolCaller object`

                Tool invocation generated by a server-side tool.

              - `BetaServerToolCaller20260120 object`

          - `BetaWebFetchToolResultBlock object`

            - `type: "web_fetch_tool_result"`

              default: web_fetch_tool_result

            - `content: BetaWebFetchToolResultErrorBlock or BetaWebFetchBlock`

              - `BetaWebFetchToolResultErrorBlock object`

                - `type: "web_fetch_tool_result_error"`

                  default: web_fetch_tool_result_error

                - `error_code: BetaWebFetchToolResultErrorCode`

                  - `"invalid_tool_input"`

                  - `"url_too_long"`

                  - `"url_not_allowed"`

                  - `"url_not_in_prior_context"`

                  - `"url_not_accessible"`

                  - `"unsupported_content_type"`

                  - `"too_many_requests"`

                  - `"max_uses_exceeded"`

                  - `"unavailable"`

                  - `"content_too_large"`

              - `BetaWebFetchBlock object`

                - `type: "web_fetch_result"`

                  default: web_fetch_result

                - `content: BetaDocumentBlock`

                  - `type: "document"`

                    default: document

                  - `citations: BetaCitationConfig or null`

                    Citation configuration for the document

                    - `enabled: boolean`

                      default: false

                  - `source: BetaBase64PDFSource or BetaPlainTextSource`

                    - `BetaBase64PDFSource object`

                      - `type: "base64"`

                      - `data: string`

                        format: byte

                      - `media_type: "application/pdf"`

                    - `BetaPlainTextSource object`

                      - `type: "text"`

                      - `data: string`

                      - `media_type: "text/plain"`

                  - `title: string or null`

                    The title of the document

                - `retrieved_at: string or null`

                  ISO 8601 timestamp when the content was retrieved

                - `url: string`

                  Fetched content URL

            - `tool_use_id: string`

              pattern: ^srvtoolu_[a-zA-Z0-9_]+$

            - `caller: optional BetaDirectCaller or BetaServerToolCaller or BetaServerToolCaller20260120`

              - `BetaDirectCaller object`

                Tool invocation directly from the model.

              - `BetaServerToolCaller object`

                Tool invocation generated by a server-side tool.

              - `BetaServerToolCaller20260120 object`

          - `BetaAdvisorToolResultBlock object`

            - `type: "advisor_tool_result"`

              default: advisor_tool_result

            - `content: BetaAdvisorToolResultErrorObject or BetaAdvisorResultBlock or BetaAdvisorRedactedResultBlock`

              - `BetaAdvisorToolResultErrorObject object`

                - `type: "advisor_tool_result_error"`

                  default: advisor_tool_result_error

                - `error_code: "max_uses_exceeded" or "prompt_too_long" or "too_many_requests" or 4 more`

                  - `"max_uses_exceeded"`

                  - `"prompt_too_long"`

                  - `"too_many_requests"`

                  - `"overloaded"`

                  - `"unavailable"`

                  - `"execution_time_exceeded"`

                  - `"model_not_found"`

              - `BetaAdvisorResultBlock object`

                - `type: "advisor_result"`

                  default: advisor_result

                - `stop_reason: string or null`

                  The advisor sub-inference's stop reason (same values as the top-level message `stop_reason`). `max_tokens` indicates the advisor's output was truncated at the tool's `max_tokens` value or the advisor model's policy cap.

                - `text: string`

              - `BetaAdvisorRedactedResultBlock object`

                - `type: "advisor_redacted_result"`

                  default: advisor_redacted_result

                - `encrypted_content: string`

                  Opaque blob containing the advisor's output. Round-trip verbatim; do not inspect or modify.

                - `stop_reason: string or null`

                  The advisor sub-inference's stop reason (same values as the top-level message `stop_reason`).

            - `tool_use_id: string`

              pattern: ^srvtoolu_[a-zA-Z0-9_]+$

          - `BetaCodeExecutionToolResultBlock object`

            - `type: "code_execution_tool_result"`

              default: code_execution_tool_result

            - `content: BetaCodeExecutionToolResultBlockContent`

              - `BetaCodeExecutionToolResultErrorObject object`

                - `type: "code_execution_tool_result_error"`

                  default: code_execution_tool_result_error

                - `error_code: BetaCodeExecutionToolResultErrorCode`

                  - `"invalid_tool_input"`

                  - `"unavailable"`

                  - `"too_many_requests"`

                  - `"execution_time_exceeded"`

              - `BetaCodeExecutionResultBlock object`

                - `type: "code_execution_result"`

                  default: code_execution_result

                - `content: array of BetaCodeExecutionOutputBlock`

                  - `type: "code_execution_output"`

                    default: code_execution_output

                  - `file_id: string`

                - `return_code: number`

                - `stderr: string`

                - `stdout: string`

              - `BetaEncryptedCodeExecutionResultBlock object`

                The output and exit code of Python code that Claude ran with the code execution tool, with standard output in encrypted form.

                The API returns this block in place of `code_execution_result` when the code called the web search tool.

                See the [programmatic tool calling guide](https://platform.claude.com/docs/en/agents-and-tools/tool-use/programmatic-tool-calling?sdk=http) to learn more about programmatic tool calling.

                - `type: "encrypted_code_execution_result"`

                  default: encrypted_code_execution_result

                - `content: array of BetaCodeExecutionOutputBlock`

                  - `type: "code_execution_output"`

                    default: code_execution_output

                  - `file_id: string`

                - `encrypted_stdout: string`

                - `return_code: number`

                - `stderr: string`

            - `tool_use_id: string`

              pattern: ^srvtoolu_[a-zA-Z0-9_]+$

          - `BetaBashCodeExecutionToolResultBlock object`

            - `type: "bash_code_execution_tool_result"`

              default: bash_code_execution_tool_result

            - `content: BetaBashCodeExecutionToolResultErrorObject or BetaBashCodeExecutionResultBlock`

              - `BetaBashCodeExecutionToolResultErrorObject object`

                - `type: "bash_code_execution_tool_result_error"`

                  default: bash_code_execution_tool_result_error

                - `error_code: "invalid_tool_input" or "unavailable" or "too_many_requests" or 2 more`

                  - `"invalid_tool_input"`

                  - `"unavailable"`

                  - `"too_many_requests"`

                  - `"execution_time_exceeded"`

                  - `"output_file_too_large"`

              - `BetaBashCodeExecutionResultBlock object`

                - `type: "bash_code_execution_result"`

                  default: bash_code_execution_result

                - `content: array of BetaBashCodeExecutionOutputBlock`

                  - `type: "bash_code_execution_output"`

                    default: bash_code_execution_output

                  - `file_id: string`

                - `return_code: number`

                - `stderr: string`

                - `stdout: string`

            - `tool_use_id: string`

              pattern: ^srvtoolu_[a-zA-Z0-9_]+$

          - `BetaTextEditorCodeExecutionToolResultBlock object`

            - `type: "text_editor_code_execution_tool_result"`

              default: text_editor_code_execution_tool_result

            - `content: BetaTextEditorCodeExecutionToolResultErrorObject or BetaTextEditorCodeExecutionViewResultBlock or BetaTextEditorCodeExecutionCreateResultBlock or BetaTextEditorCodeExecutionStrReplaceResultBlock`

              - `BetaTextEditorCodeExecutionToolResultErrorObject object`

                - `type: "text_editor_code_execution_tool_result_error"`

                  default: text_editor_code_execution_tool_result_error

                - `error_code: "invalid_tool_input" or "unavailable" or "too_many_requests" or 2 more`

                  - `"invalid_tool_input"`

                  - `"unavailable"`

                  - `"too_many_requests"`

                  - `"execution_time_exceeded"`

                  - `"file_not_found"`

                - `error_message: string or null`

              - `BetaTextEditorCodeExecutionViewResultBlock object`

                - `type: "text_editor_code_execution_view_result"`

                  default: text_editor_code_execution_view_result

                - `content: string`

                - `file_type: "text" or "image" or "pdf"`

                  - `"text"`

                  - `"image"`

                  - `"pdf"`

                - `num_lines: number or null`

                - `start_line: number or null`

                - `total_lines: number or null`

              - `BetaTextEditorCodeExecutionCreateResultBlock object`

                - `type: "text_editor_code_execution_create_result"`

                  default: text_editor_code_execution_create_result

                - `is_file_update: boolean`

              - `BetaTextEditorCodeExecutionStrReplaceResultBlock object`

                - `type: "text_editor_code_execution_str_replace_result"`

                  default: text_editor_code_execution_str_replace_result

                - `lines: array of string or null`

                - `new_lines: number or null`

                - `new_start: number or null`

                - `old_lines: number or null`

                - `old_start: number or null`

            - `tool_use_id: string`

              pattern: ^srvtoolu_[a-zA-Z0-9_]+$

          - `BetaToolSearchToolResultBlock object`

            - `type: "tool_search_tool_result"`

              default: tool_search_tool_result

            - `content: BetaToolSearchToolResultErrorObject or BetaToolSearchToolSearchResultBlock`

              - `BetaToolSearchToolResultErrorObject object`

                - `type: "tool_search_tool_result_error"`

                  default: tool_search_tool_result_error

                - `error_code: "invalid_tool_input" or "unavailable" or "too_many_requests" or "execution_time_exceeded"`

                  - `"invalid_tool_input"`

                  - `"unavailable"`

                  - `"too_many_requests"`

                  - `"execution_time_exceeded"`

                - `error_message: string or null`

              - `BetaToolSearchToolSearchResultBlock object`

                - `type: "tool_search_tool_search_result"`

                  default: tool_search_tool_search_result

                - `tool_references: array of BetaToolReferenceBlock`

                  - `type: "tool_reference"`

                    default: tool_reference

                  - `tool_name: string`

                    minLength: 1, maxLength: 256, pattern: ^[a-zA-Z0-9_-]{1,256}$

            - `tool_use_id: string`

              pattern: ^srvtoolu_[a-zA-Z0-9_]+$

          - `BetaMCPToolUseBlock object`

            - `type: "mcp_tool_use"`

              default: mcp_tool_use

            - `id: string`

              pattern: ^[a-zA-Z0-9_-]+$

            - `input: map[unknown]`

            - `name: string`

              The name of the MCP tool

            - `server_name: string`

              The name of the MCP server

          - `BetaMCPToolResultBlock object`

            - `type: "mcp_tool_result"`

              default: mcp_tool_result

            - `content: string or array of BetaMCPToolResultContent`

              - `string`

              - `BetaMCPToolResultBlockContent = array of BetaMCPToolResultContent`

                - `BetaTextBlock object`

                - `BetaMCPToolResultImageBlock object`

                  An image that an MCP tool returned. A `text` block takes the place of an image that is left out.

                  - `type: "image"`

                    default: image

                  - `source: BetaBase64ImageSource`

                    The image's media type and base64 data.

                    - `BetaBase64ImageSource object`

                      - `type: "base64"`

                      - `data: string`

                        format: byte

                      - `media_type: "image/jpeg" or "image/png" or "image/gif" or "image/webp"`

                        - `"image/jpeg"`

                        - `"image/png"`

                        - `"image/gif"`

                        - `"image/webp"`

            - `is_error: boolean`

              default: false

            - `tool_use_id: string`

              pattern: ^[a-zA-Z0-9_-]+$

          - `BetaContainerUploadBlock object`

            Response model for a file uploaded to the container.

            - `type: "container_upload"`

              default: container_upload

            - `file_id: string`

          - `BetaCompactionBlock object`

            A summary that stands in for the messages it summarizes.

            A block that carries a `signature` (the compact-2026-09-04 beta) never has
            null content. A block without a `signature` has null content when no
            summary was produced. A block with null content can be sent back as
            returned, and the server ignores it.

            - `type: "compaction"`

              default: compaction

            - `content: string or null`

              The summary text, or null when no summary was produced. Never null on a block that carries a `signature`.

            - `encrypted_content: string or null`

              Opaque metadata from prior compaction, to be round-tripped verbatim

            - `signature: optional string or null`

              Signature over the summary, to be sent back with the block verbatim

            - `tool_changes: optional array of BetaResponseToolAdditionBlock or BetaResponseToolRemovalBlock or null`

              Under compact-2026-09-04, the `tool_addition` and `tool_removal` blocks that take the request's `tools` to the tool set in effect when the summarized messages end. Absent, never `[]`, when those messages held no tool block or the server did not record the changes. The request's `tools` then apply after the summary, and a caller that still needs the changes sends them itself in a `role: "system"` message after the block. Send the block back unchanged. `null` and `[]` sent back mean absent.

              - `BetaResponseToolAdditionBlock object`

                An entry of a `compaction` block's `tool_changes`: a tool the
                compacted range made available, as a reference to a `tools` entry or
                MCP toolset, or as the tool definition in effect at the end of the
                range, by value. Send it back unchanged.

                - `type: "tool_addition"`

                  default: tool_addition

                - `tool: BetaResponseToolChangeToolReference or BetaResponseToolChangeMCPToolReference or BetaResponseToolChangeMCPToolsetReference or BetaToolChangeToolDefinition`

                  The tool made available: a reference to a `tools` entry or MCP toolset, or a `tool_definition` carrying the definition by value.

                  - `BetaResponseToolChangeToolReference object`

                    Reference to a single tool, by the name the model uses to call it, as
                    a `compaction` block's `tool_changes` entry reports it: a tool
                    declared in `tools` or defined by an earlier `tool_addition` block.
                    Send it back unchanged with the block.

                    - `type: "tool_reference"`

                      default: tool_reference

                    - `name: string`

                  - `BetaResponseToolChangeMCPToolReference object`

                    Reference to a single MCP tool, by its server and its name on that
                    server, as a `compaction` block's `tool_changes` entry reports it.
                    Send it back unchanged with the block.

                    - `type: "mcp_tool_reference"`

                      default: mcp_tool_reference

                    - `name: string`

                    - `server_name: string`

                  - `BetaResponseToolChangeMCPToolsetReference object`

                    Reference to every tool in the named MCP server's toolset, as a
                    `compaction` block's `tool_changes` entry reports it. Send it back
                    unchanged with the block.

                    - `type: "mcp_toolset_reference"`

                      default: mcp_toolset_reference

                    - `server_name: string`

                  - `BetaToolChangeToolDefinition object`

                    A tool defined by value, as a `compaction` block's `tool_changes` entry
                    reports it: `definition` is the tool's definition as it was sent, in the
                    form of a `tools` entry, without `cache_control`. Send it back unchanged
                    with the block.

                    - `type: "tool_definition"`

                      default: tool_definition

                    - `definition: BetaResponseToolUnion`

                      - `BetaResponseTool object`

                        A custom tool definition, as sent.

                        - `type: optional "custom" or null`

                        - `input_schema: BetaResponseToolInputSchema`

                          [JSON schema](https://json-schema.org/draft/2020-12) for this tool's input.

                          This defines the shape of the `input` that your tool accepts and that the model will produce.

                          - `type: "object"`

                          - `properties: optional map[unknown] or null`

                          - `required: optional array of string or null`

                        - `name: string`

                          Name of the tool.

                          This is how the tool will be called by the model and in `tool_use` blocks.

                          minLength: 1, maxLength: 128, pattern: ^[a-zA-Z0-9_-]{1,128}$

                        - `allowed_callers: optional array of "direct" or "code_execution_20250825" or "code_execution_20260120" or "code_execution_20260521"`

                          - `"direct"`

                          - `"code_execution_20250825"`

                          - `"code_execution_20260120"`

                          - `"code_execution_20260521"`

                        - `defer_loading: optional boolean`

                          If true, tool will not be included in initial system prompt. Only loaded when returned via tool_reference from tool search.

                        - `description: optional string`

                          Description of what this tool does.

                          Tool descriptions should be as detailed as possible. The more information that the model has about what the tool is and how to use it, the better it will perform. You can use natural language descriptions to reinforce important aspects of the tool input JSON schema.

                        - `eager_input_streaming: optional boolean or null`

                          Enable eager input streaming for this tool. When true, tool input parameters will be streamed incrementally as they are generated, and types will be inferred on-the-fly rather than buffering the full JSON output. When false, streaming is disabled for this tool even if the fine-grained-tool-streaming beta is active. When null (default), uses the default behavior based on beta headers.

                        - `input_examples: optional array of map[unknown]`

                        - `strict: optional boolean`

                          When true, guarantees schema validation on tool names and inputs

                      - `BetaToolBash20241022 object`

                        - `type: "bash_20241022"`

                        - `name: "bash"`

                          Name of the tool.

                          This is how the tool will be called by the model and in `tool_use` blocks.

                        - `allowed_callers: optional array of "direct" or "code_execution_20250825" or "code_execution_20260120" or "code_execution_20260521"`

                          - `"direct"`

                          - `"code_execution_20250825"`

                          - `"code_execution_20260120"`

                          - `"code_execution_20260521"`

                        - `cache_control: optional BetaCacheControlEphemeral or null`

                          Create a cache control breakpoint at this content block.

                          - `type: "ephemeral"`

                          - `ttl: optional "5m" or "1h"`

                            The time-to-live for the cache control breakpoint.

                            This may be one the following values:

                            - `5m`: 5 minutes
                            - `1h`: 1 hour

                            Defaults to `5m`. See [prompt caching pricing](https://platform.claude.com/docs/en/build-with-claude/prompt-caching?sdk=http) for details.

                            - `"5m"`

                            - `"1h"`

                        - `defer_loading: optional boolean`

                          If true, tool will not be included in initial system prompt. Only loaded when returned via tool_reference from tool search.

                        - `input_examples: optional array of map[unknown]`

                        - `strict: optional boolean`

                          When true, guarantees schema validation on tool names and inputs

                      - `BetaToolBash20250124 object`

                        - `type: "bash_20250124"`

                        - `name: "bash"`

                          Name of the tool.

                          This is how the tool will be called by the model and in `tool_use` blocks.

                        - `allowed_callers: optional array of "direct" or "code_execution_20250825" or "code_execution_20260120" or "code_execution_20260521"`

                          - `"direct"`

                          - `"code_execution_20250825"`

                          - `"code_execution_20260120"`

                          - `"code_execution_20260521"`

                        - `cache_control: optional BetaCacheControlEphemeral or null`

                          Create a cache control breakpoint at this content block.

                        - `defer_loading: optional boolean`

                          If true, tool will not be included in initial system prompt. Only loaded when returned via tool_reference from tool search.

                        - `input_examples: optional array of map[unknown]`

                        - `strict: optional boolean`

                          When true, guarantees schema validation on tool names and inputs

                      - `BetaCodeExecutionTool20250522 object`

                        - `type: "code_execution_20250522"`

                        - `name: "code_execution"`

                          Name of the tool.

                          This is how the tool will be called by the model and in `tool_use` blocks.

                        - `allowed_callers: optional array of "direct" or "code_execution_20250825" or "code_execution_20260120" or "code_execution_20260521"`

                          - `"direct"`

                          - `"code_execution_20250825"`

                          - `"code_execution_20260120"`

                          - `"code_execution_20260521"`

                        - `cache_control: optional BetaCacheControlEphemeral or null`

                          Create a cache control breakpoint at this content block.

                        - `defer_loading: optional boolean`

                          If true, tool will not be included in initial system prompt. Only loaded when returned via tool_reference from tool search.

                        - `strict: optional boolean`

                          When true, guarantees schema validation on tool names and inputs

                      - `BetaCodeExecutionTool20250825 object`

                        - `type: "code_execution_20250825"`

                        - `name: "code_execution"`

                          Name of the tool.

                          This is how the tool will be called by the model and in `tool_use` blocks.

                        - `allowed_callers: optional array of "direct" or "code_execution_20250825" or "code_execution_20260120" or "code_execution_20260521"`

                          - `"direct"`

                          - `"code_execution_20250825"`

                          - `"code_execution_20260120"`

                          - `"code_execution_20260521"`

                        - `cache_control: optional BetaCacheControlEphemeral or null`

                          Create a cache control breakpoint at this content block.

                        - `defer_loading: optional boolean`

                          If true, tool will not be included in initial system prompt. Only loaded when returned via tool_reference from tool search.

                        - `strict: optional boolean`

                          When true, guarantees schema validation on tool names and inputs

                      - `BetaCodeExecutionTool20260120 object`

                        A `tools` entry for the code execution tool, version `code_execution_20260120`. It adds REPL state persistence to version `code_execution_20250825`.

                        REPL state persistence applies with programmatic tool calling. With it, the Python interpreter state, such as variable bindings, persists across requests that reuse the container.

                        See the [code execution tool guide](https://platform.claude.com/docs/en/agents-and-tools/tool-use/code-execution-tool?sdk=http#tool-versions) to learn what each tool version adds.

                        - `type: "code_execution_20260120"`

                        - `name: "code_execution"`

                          Name of the tool.

                          This is how the tool will be called by the model and in `tool_use` blocks.

                        - `allowed_callers: optional array of "direct" or "code_execution_20250825" or "code_execution_20260120" or "code_execution_20260521"`

                          - `"direct"`

                          - `"code_execution_20250825"`

                          - `"code_execution_20260120"`

                          - `"code_execution_20260521"`

                        - `cache_control: optional BetaCacheControlEphemeral or null`

                          Create a cache control breakpoint at this content block.

                        - `defer_loading: optional boolean`

                          If true, tool will not be included in initial system prompt. Only loaded when returned via tool_reference from tool search.

                        - `strict: optional boolean`

                          When true, guarantees schema validation on tool names and inputs

                      - `BetaCodeExecutionTool20260521 object`

                        Code execution tool with REPL state persistence.

                        - `type: "code_execution_20260521"`

                        - `name: "code_execution"`

                          Name of the tool.

                          This is how the tool will be called by the model and in `tool_use` blocks.

                        - `allowed_callers: optional array of "direct" or "code_execution_20250825" or "code_execution_20260120" or "code_execution_20260521"`

                          - `"direct"`

                          - `"code_execution_20250825"`

                          - `"code_execution_20260120"`

                          - `"code_execution_20260521"`

                        - `cache_control: optional BetaCacheControlEphemeral or null`

                          Create a cache control breakpoint at this content block.

                        - `defer_loading: optional boolean`

                          If true, tool will not be included in initial system prompt. Only loaded when returned via tool_reference from tool search.

                        - `strict: optional boolean`

                          When true, guarantees schema validation on tool names and inputs

                      - `BetaBrowserToolset20260801 object`

                        The browser toolset: a single `tools[]` entry (carrying no
                        `name`) that declares the browser tool family. The model is served
                        the family's tool with any members disabled via `configs` removed
                        from its schema.

                        - `type: "browser_toolset_20260801"`

                        - `cache_control: optional BetaCacheControlEphemeral or null`

                          Create a cache control breakpoint at this content block.

                        - `configs: optional BetaBrowserToolsetConfigs or null`

                          Sparse per-member overrides, keyed by member name. Absent, null, and {} are equivalent; a member's defaults apply wherever its key is absent.

                          - `type: optional BetaBrowserTypeConfig or null`

                            `type`'s config overrides.

                            - `defer_loading: optional boolean or null`

                              Defer loading for this member. Must resolve to the same value on every enabled member of the toolset.

                            - `enabled: optional boolean or null`

                              Whether this member is offered to the model. Default is per member, per the toolset's documentation. A member whose enabled resolves false is withheld from the served schema.

                          - `close_tab: optional BetaBrowserCloseTabConfig or null`

                            `close_tab`'s config overrides.

                            - `defer_loading: optional boolean or null`

                              Defer loading for this member. Must resolve to the same value on every enabled member of the toolset.

                            - `enabled: optional boolean or null`

                              Whether this member is offered to the model. Default is per member, per the toolset's documentation. A member whose enabled resolves false is withheld from the served schema.

                          - `double_click: optional BetaBrowserDoubleClickConfig or null`

                            `double_click`'s config overrides.

                            - `defer_loading: optional boolean or null`

                              Defer loading for this member. Must resolve to the same value on every enabled member of the toolset.

                            - `enabled: optional boolean or null`

                              Whether this member is offered to the model. Default is per member, per the toolset's documentation. A member whose enabled resolves false is withheld from the served schema.

                          - `file_upload: optional BetaBrowserFileUploadConfig or null`

                            `file_upload`'s config overrides.

                            - `defer_loading: optional boolean or null`

                              Defer loading for this member. Must resolve to the same value on every enabled member of the toolset.

                            - `enabled: optional boolean or null`

                              Whether this member is offered to the model. Default is per member, per the toolset's documentation. A member whose enabled resolves false is withheld from the served schema.

                          - `find: optional BetaBrowserFindConfig or null`

                            `find`'s config overrides.

                            - `defer_loading: optional boolean or null`

                              Defer loading for this member. Must resolve to the same value on every enabled member of the toolset.

                            - `enabled: optional boolean or null`

                              Whether this member is offered to the model. Default is per member, per the toolset's documentation. A member whose enabled resolves false is withheld from the served schema.

                          - `form_input: optional BetaBrowserFormInputConfig or null`

                            `form_input`'s config overrides.

                            - `defer_loading: optional boolean or null`

                              Defer loading for this member. Must resolve to the same value on every enabled member of the toolset.

                            - `enabled: optional boolean or null`

                              Whether this member is offered to the model. Default is per member, per the toolset's documentation. A member whose enabled resolves false is withheld from the served schema.

                          - `get_page_text: optional BetaBrowserGetPageTextConfig or null`

                            `get_page_text`'s config overrides.

                            - `defer_loading: optional boolean or null`

                              Defer loading for this member. Must resolve to the same value on every enabled member of the toolset.

                            - `enabled: optional boolean or null`

                              Whether this member is offered to the model. Default is per member, per the toolset's documentation. A member whose enabled resolves false is withheld from the served schema.

                          - `hold_key: optional BetaBrowserHoldKeyConfig or null`

                            `hold_key`'s config overrides.

                            - `defer_loading: optional boolean or null`

                              Defer loading for this member. Must resolve to the same value on every enabled member of the toolset.

                            - `enabled: optional boolean or null`

                              Whether this member is offered to the model. Default is per member, per the toolset's documentation. A member whose enabled resolves false is withheld from the served schema.

                          - `hover: optional BetaBrowserHoverConfig or null`

                            `hover`'s config overrides.

                            - `defer_loading: optional boolean or null`

                              Defer loading for this member. Must resolve to the same value on every enabled member of the toolset.

                            - `enabled: optional boolean or null`

                              Whether this member is offered to the model. Default is per member, per the toolset's documentation. A member whose enabled resolves false is withheld from the served schema.

                          - `javascript_exec: optional BetaBrowserJavaScriptExecConfig or null`

                            `javascript_exec`'s config overrides.

                            - `defer_loading: optional boolean or null`

                              Defer loading for this member. Must resolve to the same value on every enabled member of the toolset.

                            - `enabled: optional boolean or null`

                              Whether this member is offered to the model. Default is per member, per the toolset's documentation. A member whose enabled resolves false is withheld from the served schema.

                          - `key: optional BetaBrowserKeyConfig or null`

                            `key`'s config overrides.

                            - `defer_loading: optional boolean or null`

                              Defer loading for this member. Must resolve to the same value on every enabled member of the toolset.

                            - `enabled: optional boolean or null`

                              Whether this member is offered to the model. Default is per member, per the toolset's documentation. A member whose enabled resolves false is withheld from the served schema.

                          - `left_click: optional BetaBrowserLeftClickConfig or null`

                            `left_click`'s config overrides.

                            - `defer_loading: optional boolean or null`

                              Defer loading for this member. Must resolve to the same value on every enabled member of the toolset.

                            - `enabled: optional boolean or null`

                              Whether this member is offered to the model. Default is per member, per the toolset's documentation. A member whose enabled resolves false is withheld from the served schema.

                          - `left_click_drag: optional BetaBrowserLeftClickDragConfig or null`

                            `left_click_drag`'s config overrides.

                            - `defer_loading: optional boolean or null`

                              Defer loading for this member. Must resolve to the same value on every enabled member of the toolset.

                            - `enabled: optional boolean or null`

                              Whether this member is offered to the model. Default is per member, per the toolset's documentation. A member whose enabled resolves false is withheld from the served schema.

                          - `left_mouse_down: optional BetaBrowserLeftMouseDownConfig or null`

                            `left_mouse_down`'s config overrides.

                            - `defer_loading: optional boolean or null`

                              Defer loading for this member. Must resolve to the same value on every enabled member of the toolset.

                            - `enabled: optional boolean or null`

                              Whether this member is offered to the model. Default is per member, per the toolset's documentation. A member whose enabled resolves false is withheld from the served schema.

                          - `left_mouse_up: optional BetaBrowserLeftMouseUpConfig or null`

                            `left_mouse_up`'s config overrides.

                            - `defer_loading: optional boolean or null`

                              Defer loading for this member. Must resolve to the same value on every enabled member of the toolset.

                            - `enabled: optional boolean or null`

                              Whether this member is offered to the model. Default is per member, per the toolset's documentation. A member whose enabled resolves false is withheld from the served schema.

                          - `list_tabs: optional BetaBrowserListTabsConfig or null`

                            `list_tabs`'s config overrides.

                            - `defer_loading: optional boolean or null`

                              Defer loading for this member. Must resolve to the same value on every enabled member of the toolset.

                            - `enabled: optional boolean or null`

                              Whether this member is offered to the model. Default is per member, per the toolset's documentation. A member whose enabled resolves false is withheld from the served schema.

                          - `middle_click: optional BetaBrowserMiddleClickConfig or null`

                            `middle_click`'s config overrides.

                            - `defer_loading: optional boolean or null`

                              Defer loading for this member. Must resolve to the same value on every enabled member of the toolset.

                            - `enabled: optional boolean or null`

                              Whether this member is offered to the model. Default is per member, per the toolset's documentation. A member whose enabled resolves false is withheld from the served schema.

                          - `mouse_move: optional BetaBrowserMouseMoveConfig or null`

                            `mouse_move`'s config overrides.

                            - `defer_loading: optional boolean or null`

                              Defer loading for this member. Must resolve to the same value on every enabled member of the toolset.

                            - `enabled: optional boolean or null`

                              Whether this member is offered to the model. Default is per member, per the toolset's documentation. A member whose enabled resolves false is withheld from the served schema.

                          - `navigate: optional BetaBrowserNavigateConfig or null`

                            `navigate`'s config overrides.

                            - `defer_loading: optional boolean or null`

                              Defer loading for this member. Must resolve to the same value on every enabled member of the toolset.

                            - `enabled: optional boolean or null`

                              Whether this member is offered to the model. Default is per member, per the toolset's documentation. A member whose enabled resolves false is withheld from the served schema.

                          - `new_tab: optional BetaBrowserNewTabConfig or null`

                            `new_tab`'s config overrides.

                            - `defer_loading: optional boolean or null`

                              Defer loading for this member. Must resolve to the same value on every enabled member of the toolset.

                            - `enabled: optional boolean or null`

                              Whether this member is offered to the model. Default is per member, per the toolset's documentation. A member whose enabled resolves false is withheld from the served schema.

                          - `read_console: optional BetaBrowserReadConsoleConfig or null`

                            `read_console`'s config overrides.

                            - `defer_loading: optional boolean or null`

                              Defer loading for this member. Must resolve to the same value on every enabled member of the toolset.

                            - `enabled: optional boolean or null`

                              Whether this member is offered to the model. Default is per member, per the toolset's documentation. A member whose enabled resolves false is withheld from the served schema.

                          - `read_network: optional BetaBrowserReadNetworkConfig or null`

                            `read_network`'s config overrides.

                            - `defer_loading: optional boolean or null`

                              Defer loading for this member. Must resolve to the same value on every enabled member of the toolset.

                            - `enabled: optional boolean or null`

                              Whether this member is offered to the model. Default is per member, per the toolset's documentation. A member whose enabled resolves false is withheld from the served schema.

                          - `read_page: optional BetaBrowserReadPageConfig or null`

                            `read_page`'s config overrides.

                            - `defer_loading: optional boolean or null`

                              Defer loading for this member. Must resolve to the same value on every enabled member of the toolset.

                            - `enabled: optional boolean or null`

                              Whether this member is offered to the model. Default is per member, per the toolset's documentation. A member whose enabled resolves false is withheld from the served schema.

                          - `right_click: optional BetaBrowserRightClickConfig or null`

                            `right_click`'s config overrides.

                            - `defer_loading: optional boolean or null`

                              Defer loading for this member. Must resolve to the same value on every enabled member of the toolset.

                            - `enabled: optional boolean or null`

                              Whether this member is offered to the model. Default is per member, per the toolset's documentation. A member whose enabled resolves false is withheld from the served schema.

                          - `screenshot: optional BetaBrowserScreenshotConfig or null`

                            `screenshot`'s config overrides.

                            - `defer_loading: optional boolean or null`

                              Defer loading for this member. Must resolve to the same value on every enabled member of the toolset.

                            - `enabled: optional boolean or null`

                              Whether this member is offered to the model. Default is per member, per the toolset's documentation. A member whose enabled resolves false is withheld from the served schema.

                          - `scroll: optional BetaBrowserScrollConfig or null`

                            `scroll`'s config overrides.

                            - `defer_loading: optional boolean or null`

                              Defer loading for this member. Must resolve to the same value on every enabled member of the toolset.

                            - `enabled: optional boolean or null`

                              Whether this member is offered to the model. Default is per member, per the toolset's documentation. A member whose enabled resolves false is withheld from the served schema.

                          - `scroll_to: optional BetaBrowserScrollToConfig or null`

                            `scroll_to`'s config overrides.

                            - `defer_loading: optional boolean or null`

                              Defer loading for this member. Must resolve to the same value on every enabled member of the toolset.

                            - `enabled: optional boolean or null`

                              Whether this member is offered to the model. Default is per member, per the toolset's documentation. A member whose enabled resolves false is withheld from the served schema.

                          - `switch_tab: optional BetaBrowserSwitchTabConfig or null`

                            `switch_tab`'s config overrides.

                            - `defer_loading: optional boolean or null`

                              Defer loading for this member. Must resolve to the same value on every enabled member of the toolset.

                            - `enabled: optional boolean or null`

                              Whether this member is offered to the model. Default is per member, per the toolset's documentation. A member whose enabled resolves false is withheld from the served schema.

                          - `triple_click: optional BetaBrowserTripleClickConfig or null`

                            `triple_click`'s config overrides.

                            - `defer_loading: optional boolean or null`

                              Defer loading for this member. Must resolve to the same value on every enabled member of the toolset.

                            - `enabled: optional boolean or null`

                              Whether this member is offered to the model. Default is per member, per the toolset's documentation. A member whose enabled resolves false is withheld from the served schema.

                          - `wait: optional BetaBrowserWaitConfig or null`

                            `wait`'s config overrides.

                            - `defer_loading: optional boolean or null`

                              Defer loading for this member. Must resolve to the same value on every enabled member of the toolset.

                            - `enabled: optional boolean or null`

                              Whether this member is offered to the model. Default is per member, per the toolset's documentation. A member whose enabled resolves false is withheld from the served schema.

                          - `zoom: optional BetaBrowserZoomConfig or null`

                            `zoom`'s config overrides.

                            - `defer_loading: optional boolean or null`

                              Defer loading for this member. Must resolve to the same value on every enabled member of the toolset.

                            - `enabled: optional boolean or null`

                              Whether this member is offered to the model. Default is per member, per the toolset's documentation. A member whose enabled resolves false is withheld from the served schema.

                      - `BetaToolComputerUse20241022 object`

                        - `type: "computer_20241022"`

                        - `display_height_px: number`

                          The height of the display in pixels.

                          minimum: 1

                        - `display_width_px: number`

                          The width of the display in pixels.

                          minimum: 1

                        - `name: "computer"`

                          Name of the tool.

                          This is how the tool will be called by the model and in `tool_use` blocks.

                        - `allowed_callers: optional array of "direct" or "code_execution_20250825" or "code_execution_20260120" or "code_execution_20260521"`

                          - `"direct"`

                          - `"code_execution_20250825"`

                          - `"code_execution_20260120"`

                          - `"code_execution_20260521"`

                        - `cache_control: optional BetaCacheControlEphemeral or null`

                          Create a cache control breakpoint at this content block.

                        - `defer_loading: optional boolean`

                          If true, tool will not be included in initial system prompt. Only loaded when returned via tool_reference from tool search.

                        - `display_number: optional number or null`

                          The X11 display number (e.g. 0, 1) for the display.

                          minimum: 0

                        - `input_examples: optional array of map[unknown]`

                        - `strict: optional boolean`

                          When true, guarantees schema validation on tool names and inputs

                      - `BetaMemoryTool20250818 object`

                        - `type: "memory_20250818"`

                        - `name: "memory"`

                          Name of the tool.

                          This is how the tool will be called by the model and in `tool_use` blocks.

                        - `allowed_callers: optional array of "direct" or "code_execution_20250825" or "code_execution_20260120" or "code_execution_20260521"`

                          - `"direct"`

                          - `"code_execution_20250825"`

                          - `"code_execution_20260120"`

                          - `"code_execution_20260521"`

                        - `cache_control: optional BetaCacheControlEphemeral or null`

                          Create a cache control breakpoint at this content block.

                        - `defer_loading: optional boolean`

                          If true, tool will not be included in initial system prompt. Only loaded when returned via tool_reference from tool search.

                        - `input_examples: optional array of map[unknown]`

                        - `strict: optional boolean`

                          When true, guarantees schema validation on tool names and inputs

                      - `BetaToolComputerUse20250124 object`

                        - `type: "computer_20250124"`

                        - `display_height_px: number`

                          The height of the display in pixels.

                          minimum: 1

                        - `display_width_px: number`

                          The width of the display in pixels.

                          minimum: 1

                        - `name: "computer"`

                          Name of the tool.

                          This is how the tool will be called by the model and in `tool_use` blocks.

                        - `allowed_callers: optional array of "direct" or "code_execution_20250825" or "code_execution_20260120" or "code_execution_20260521"`

                          - `"direct"`

                          - `"code_execution_20250825"`

                          - `"code_execution_20260120"`

                          - `"code_execution_20260521"`

                        - `cache_control: optional BetaCacheControlEphemeral or null`

                          Create a cache control breakpoint at this content block.

                        - `defer_loading: optional boolean`

                          If true, tool will not be included in initial system prompt. Only loaded when returned via tool_reference from tool search.

                        - `display_number: optional number or null`

                          The X11 display number (e.g. 0, 1) for the display.

                          minimum: 0

                        - `input_examples: optional array of map[unknown]`

                        - `strict: optional boolean`

                          When true, guarantees schema validation on tool names and inputs

                      - `BetaToolTextEditor20241022 object`

                        - `type: "text_editor_20241022"`

                        - `name: "str_replace_editor"`

                          Name of the tool.

                          This is how the tool will be called by the model and in `tool_use` blocks.

                        - `allowed_callers: optional array of "direct" or "code_execution_20250825" or "code_execution_20260120" or "code_execution_20260521"`

                          - `"direct"`

                          - `"code_execution_20250825"`

                          - `"code_execution_20260120"`

                          - `"code_execution_20260521"`

                        - `cache_control: optional BetaCacheControlEphemeral or null`

                          Create a cache control breakpoint at this content block.

                        - `defer_loading: optional boolean`

                          If true, tool will not be included in initial system prompt. Only loaded when returned via tool_reference from tool search.

                        - `input_examples: optional array of map[unknown]`

                        - `strict: optional boolean`

                          When true, guarantees schema validation on tool names and inputs

                      - `BetaToolComputerUse20251124 object`

                        - `type: "computer_20251124"`

                        - `display_height_px: number`

                          The height of the display in pixels.

                          minimum: 1

                        - `display_width_px: number`

                          The width of the display in pixels.

                          minimum: 1

                        - `name: "computer"`

                          Name of the tool.

                          This is how the tool will be called by the model and in `tool_use` blocks.

                        - `allowed_callers: optional array of "direct" or "code_execution_20250825" or "code_execution_20260120" or "code_execution_20260521"`

                          - `"direct"`

                          - `"code_execution_20250825"`

                          - `"code_execution_20260120"`

                          - `"code_execution_20260521"`

                        - `cache_control: optional BetaCacheControlEphemeral or null`

                          Create a cache control breakpoint at this content block.

                        - `defer_loading: optional boolean`

                          If true, tool will not be included in initial system prompt. Only loaded when returned via tool_reference from tool search.

                        - `display_number: optional number or null`

                          The X11 display number (e.g. 0, 1) for the display.

                          minimum: 0

                        - `enable_zoom: optional boolean`

                          Whether to enable an action to take a zoomed-in screenshot of the screen.

                        - `input_examples: optional array of map[unknown]`

                        - `strict: optional boolean`

                          When true, guarantees schema validation on tool names and inputs

                      - `BetaComputerToolset20260801 object`

                        The computer toolset: a single `tools[]` entry (carrying no
                        `name`) that declares the computer tool family. The model is
                        served the family's tool with any members disabled via `configs`
                        removed from its schema. Every member is enabled by default, zoom
                        included. The single-tool options `display_number` and
                        `enable_zoom` are not fields of a toolset entry — it carries only
                        `type`, `configs`, and `cache_control`; zoom is controlled
                        via `configs.zoom.enabled`.

                        - `type: "computer_toolset_20260801"`

                        - `cache_control: optional BetaCacheControlEphemeral or null`

                          Create a cache control breakpoint at this content block.

                        - `configs: optional BetaComputerToolsetConfigs or null`

                          Sparse per-member overrides, keyed by member name. Absent, null, and {} are equivalent; a member's defaults apply wherever its key is absent.

                          - `type: optional BetaComputerTypeConfig or null`

                            `type`'s config overrides.

                            - `defer_loading: optional boolean or null`

                              Defer loading for this member. Must resolve to the same value on every enabled member of the toolset.

                            - `enabled: optional boolean or null`

                              Whether this member is offered to the model. Default is per member, per the toolset's documentation. A member whose enabled resolves false is withheld from the served schema.

                          - `cursor_position: optional BetaComputerCursorPositionConfig or null`

                            `cursor_position`'s config overrides.

                            - `defer_loading: optional boolean or null`

                              Defer loading for this member. Must resolve to the same value on every enabled member of the toolset.

                            - `enabled: optional boolean or null`

                              Whether this member is offered to the model. Default is per member, per the toolset's documentation. A member whose enabled resolves false is withheld from the served schema.

                          - `double_click: optional BetaComputerDoubleClickConfig or null`

                            `double_click`'s config overrides.

                            - `defer_loading: optional boolean or null`

                              Defer loading for this member. Must resolve to the same value on every enabled member of the toolset.

                            - `enabled: optional boolean or null`

                              Whether this member is offered to the model. Default is per member, per the toolset's documentation. A member whose enabled resolves false is withheld from the served schema.

                          - `hold_key: optional BetaComputerHoldKeyConfig or null`

                            `hold_key`'s config overrides.

                            - `defer_loading: optional boolean or null`

                              Defer loading for this member. Must resolve to the same value on every enabled member of the toolset.

                            - `enabled: optional boolean or null`

                              Whether this member is offered to the model. Default is per member, per the toolset's documentation. A member whose enabled resolves false is withheld from the served schema.

                          - `key: optional BetaComputerKeyConfig or null`

                            `key`'s config overrides.

                            - `defer_loading: optional boolean or null`

                              Defer loading for this member. Must resolve to the same value on every enabled member of the toolset.

                            - `enabled: optional boolean or null`

                              Whether this member is offered to the model. Default is per member, per the toolset's documentation. A member whose enabled resolves false is withheld from the served schema.

                          - `left_click: optional BetaComputerLeftClickConfig or null`

                            `left_click`'s config overrides.

                            - `defer_loading: optional boolean or null`

                              Defer loading for this member. Must resolve to the same value on every enabled member of the toolset.

                            - `enabled: optional boolean or null`

                              Whether this member is offered to the model. Default is per member, per the toolset's documentation. A member whose enabled resolves false is withheld from the served schema.

                          - `left_click_drag: optional BetaComputerLeftClickDragConfig or null`

                            `left_click_drag`'s config overrides.

                            - `defer_loading: optional boolean or null`

                              Defer loading for this member. Must resolve to the same value on every enabled member of the toolset.

                            - `enabled: optional boolean or null`

                              Whether this member is offered to the model. Default is per member, per the toolset's documentation. A member whose enabled resolves false is withheld from the served schema.

                          - `left_mouse_down: optional BetaComputerLeftMouseDownConfig or null`

                            `left_mouse_down`'s config overrides.

                            - `defer_loading: optional boolean or null`

                              Defer loading for this member. Must resolve to the same value on every enabled member of the toolset.

                            - `enabled: optional boolean or null`

                              Whether this member is offered to the model. Default is per member, per the toolset's documentation. A member whose enabled resolves false is withheld from the served schema.

                          - `left_mouse_up: optional BetaComputerLeftMouseUpConfig or null`

                            `left_mouse_up`'s config overrides.

                            - `defer_loading: optional boolean or null`

                              Defer loading for this member. Must resolve to the same value on every enabled member of the toolset.

                            - `enabled: optional boolean or null`

                              Whether this member is offered to the model. Default is per member, per the toolset's documentation. A member whose enabled resolves false is withheld from the served schema.

                          - `middle_click: optional BetaComputerMiddleClickConfig or null`

                            `middle_click`'s config overrides.

                            - `defer_loading: optional boolean or null`

                              Defer loading for this member. Must resolve to the same value on every enabled member of the toolset.

                            - `enabled: optional boolean or null`

                              Whether this member is offered to the model. Default is per member, per the toolset's documentation. A member whose enabled resolves false is withheld from the served schema.

                          - `mouse_move: optional BetaComputerMouseMoveConfig or null`

                            `mouse_move`'s config overrides.

                            - `defer_loading: optional boolean or null`

                              Defer loading for this member. Must resolve to the same value on every enabled member of the toolset.

                            - `enabled: optional boolean or null`

                              Whether this member is offered to the model. Default is per member, per the toolset's documentation. A member whose enabled resolves false is withheld from the served schema.

                          - `right_click: optional BetaComputerRightClickConfig or null`

                            `right_click`'s config overrides.

                            - `defer_loading: optional boolean or null`

                              Defer loading for this member. Must resolve to the same value on every enabled member of the toolset.

                            - `enabled: optional boolean or null`

                              Whether this member is offered to the model. Default is per member, per the toolset's documentation. A member whose enabled resolves false is withheld from the served schema.

                          - `screenshot: optional BetaComputerScreenshotConfig or null`

                            `screenshot`'s config overrides.

                            - `defer_loading: optional boolean or null`

                              Defer loading for this member. Must resolve to the same value on every enabled member of the toolset.

                            - `enabled: optional boolean or null`

                              Whether this member is offered to the model. Default is per member, per the toolset's documentation. A member whose enabled resolves false is withheld from the served schema.

                          - `scroll: optional BetaComputerScrollConfig or null`

                            `scroll`'s config overrides.

                            - `defer_loading: optional boolean or null`

                              Defer loading for this member. Must resolve to the same value on every enabled member of the toolset.

                            - `enabled: optional boolean or null`

                              Whether this member is offered to the model. Default is per member, per the toolset's documentation. A member whose enabled resolves false is withheld from the served schema.

                          - `triple_click: optional BetaComputerTripleClickConfig or null`

                            `triple_click`'s config overrides.

                            - `defer_loading: optional boolean or null`

                              Defer loading for this member. Must resolve to the same value on every enabled member of the toolset.

                            - `enabled: optional boolean or null`

                              Whether this member is offered to the model. Default is per member, per the toolset's documentation. A member whose enabled resolves false is withheld from the served schema.

                          - `wait: optional BetaComputerWaitConfig or null`

                            `wait`'s config overrides.

                            - `defer_loading: optional boolean or null`

                              Defer loading for this member. Must resolve to the same value on every enabled member of the toolset.

                            - `enabled: optional boolean or null`

                              Whether this member is offered to the model. Default is per member, per the toolset's documentation. A member whose enabled resolves false is withheld from the served schema.

                          - `zoom: optional BetaComputerZoomConfig or null`

                            `zoom`'s config overrides.

                            - `defer_loading: optional boolean or null`

                              Defer loading for this member. Must resolve to the same value on every enabled member of the toolset.

                            - `enabled: optional boolean or null`

                              Whether this member is offered to the model. Default is per member, per the toolset's documentation. A member whose enabled resolves false is withheld from the served schema.

                      - `BetaToolTextEditor20250124 object`

                        - `type: "text_editor_20250124"`

                        - `name: "str_replace_editor"`

                          Name of the tool.

                          This is how the tool will be called by the model and in `tool_use` blocks.

                        - `allowed_callers: optional array of "direct" or "code_execution_20250825" or "code_execution_20260120" or "code_execution_20260521"`

                          - `"direct"`

                          - `"code_execution_20250825"`

                          - `"code_execution_20260120"`

                          - `"code_execution_20260521"`

                        - `cache_control: optional BetaCacheControlEphemeral or null`

                          Create a cache control breakpoint at this content block.

                        - `defer_loading: optional boolean`

                          If true, tool will not be included in initial system prompt. Only loaded when returned via tool_reference from tool search.

                        - `input_examples: optional array of map[unknown]`

                        - `strict: optional boolean`

                          When true, guarantees schema validation on tool names and inputs

                      - `BetaToolTextEditor20250429 object`

                        - `type: "text_editor_20250429"`

                        - `name: "str_replace_based_edit_tool"`

                          Name of the tool.

                          This is how the tool will be called by the model and in `tool_use` blocks.

                        - `allowed_callers: optional array of "direct" or "code_execution_20250825" or "code_execution_20260120" or "code_execution_20260521"`

                          - `"direct"`

                          - `"code_execution_20250825"`

                          - `"code_execution_20260120"`

                          - `"code_execution_20260521"`

                        - `cache_control: optional BetaCacheControlEphemeral or null`

                          Create a cache control breakpoint at this content block.

                        - `defer_loading: optional boolean`

                          If true, tool will not be included in initial system prompt. Only loaded when returned via tool_reference from tool search.

                        - `input_examples: optional array of map[unknown]`

                        - `strict: optional boolean`

                          When true, guarantees schema validation on tool names and inputs

                      - `BetaToolTextEditor20250728 object`

                        - `type: "text_editor_20250728"`

                        - `name: "str_replace_based_edit_tool"`

                          Name of the tool.

                          This is how the tool will be called by the model and in `tool_use` blocks.

                        - `allowed_callers: optional array of "direct" or "code_execution_20250825" or "code_execution_20260120" or "code_execution_20260521"`

                          - `"direct"`

                          - `"code_execution_20250825"`

                          - `"code_execution_20260120"`

                          - `"code_execution_20260521"`

                        - `cache_control: optional BetaCacheControlEphemeral or null`

                          Create a cache control breakpoint at this content block.

                        - `defer_loading: optional boolean`

                          If true, tool will not be included in initial system prompt. Only loaded when returned via tool_reference from tool search.

                        - `input_examples: optional array of map[unknown]`

                        - `max_characters: optional number or null`

                          Maximum number of characters to display when viewing a file. If not specified, defaults to displaying the full file.

                          minimum: 1

                        - `strict: optional boolean`

                          When true, guarantees schema validation on tool names and inputs

                      - `BetaWebSearchTool20250305 object`

                        - `type: "web_search_20250305"`

                        - `name: "web_search"`

                          Name of the tool.

                          This is how the tool will be called by the model and in `tool_use` blocks.

                        - `allowed_callers: optional array of "direct" or "code_execution_20250825" or "code_execution_20260120" or "code_execution_20260521"`

                          - `"direct"`

                          - `"code_execution_20250825"`

                          - `"code_execution_20260120"`

                          - `"code_execution_20260521"`

                        - `allowed_domains: optional array of string or null`

                          If provided, only these domains will be included in results. Cannot be used alongside `blocked_domains`.

                        - `blocked_domains: optional array of string or null`

                          If provided, these domains will never appear in results. Cannot be used alongside `allowed_domains`.

                        - `cache_control: optional BetaCacheControlEphemeral or null`

                          Create a cache control breakpoint at this content block.

                        - `defer_loading: optional boolean`

                          If true, tool will not be included in initial system prompt. Only loaded when returned via tool_reference from tool search.

                        - `max_uses: optional number or null`

                          Maximum number of times the tool can be used in the API request.

                          minimum: 1

                        - `strict: optional boolean`

                          When true, guarantees schema validation on tool names and inputs

                        - `user_location: optional BetaUserLocation or null`

                          Parameters for the user's location. Used to provide more relevant search results.

                          - `type: "approximate"`

                          - `city: optional string or null`

                            The city of the user.

                            minLength: 1, maxLength: 255

                          - `country: optional string or null`

                            The two letter [ISO country code](https://en.wikipedia.org/wiki/ISO_3166-1_alpha-2) of the user.

                            minLength: 2, maxLength: 2

                          - `region: optional string or null`

                            The region of the user.

                            minLength: 1, maxLength: 255

                          - `timezone: optional string or null`

                            The [IANA timezone](https://nodatime.org/TimeZones) of the user.

                            minLength: 1, maxLength: 255

                      - `BetaWebFetchTool20250910 object`

                        - `type: "web_fetch_20250910"`

                        - `name: "web_fetch"`

                          Name of the tool.

                          This is how the tool will be called by the model and in `tool_use` blocks.

                        - `allowed_callers: optional array of "direct" or "code_execution_20250825" or "code_execution_20260120" or "code_execution_20260521"`

                          - `"direct"`

                          - `"code_execution_20250825"`

                          - `"code_execution_20260120"`

                          - `"code_execution_20260521"`

                        - `allowed_domains: optional array of string or null`

                          List of domains to allow fetching from

                        - `blocked_domains: optional array of string or null`

                          List of domains to block fetching from

                        - `cache_control: optional BetaCacheControlEphemeral or null`

                          Create a cache control breakpoint at this content block.

                        - `citations: optional BetaCitationsConfigParam or null`

                          Citations configuration for fetched documents. Citations are disabled by default.

                          - `enabled: optional boolean`

                        - `defer_loading: optional boolean`

                          If true, tool will not be included in initial system prompt. Only loaded when returned via tool_reference from tool search.

                        - `max_content_tokens: optional number or null`

                          Maximum number of tokens used by including web page text content in the context. The limit is approximate and does not apply to binary content such as PDFs.

                          minimum: 1

                        - `max_uses: optional number or null`

                          Maximum number of times the tool can be used in the API request.

                          minimum: 1

                        - `strict: optional boolean`

                          When true, guarantees schema validation on tool names and inputs

                        - `url_sources: optional BetaWebFetchURLSources or null`

                          Which sources contribute to the set of URLs the tool may fetch. Omitted means every source.

                          - `client_tool_results: optional BetaWebFetchURLSourceAll or BetaWebFetchURLSourceNone or BetaWebFetchURLSourceOnly or BetaWebFetchURLSourceExcept`

                            Which client tools' results contribute fetchable URLs: "all", "none", or an only or except list of client tool names from tools[].

                            - `BetaWebFetchURLSourceAll object`

                              The `url_sources` variant under which a source contributes in
                              full: every result of the tool filter's source, or all user input.

                              - `type: "all"`

                            - `BetaWebFetchURLSourceNone object`

                              The `url_sources` variant under which a source contributes nothing:
                              no result of the tool filter's source, or no user input.

                              - `type: "none"`

                            - `BetaWebFetchURLSourceOnly object`

                              The tool filter variant under which only the named tools' results
                              contribute.

                              - `type: "only"`

                              - `tools: array of BetaWebFetchURLSourceToolReference`

                                - `type: "tool_reference"`

                                - `name: string`

                            - `BetaWebFetchURLSourceExcept object`

                              The tool filter variant under which every result but the named
                              tools' contributes.

                              - `type: "except"`

                              - `tools: array of BetaWebFetchURLSourceToolReference`

                                - `type: "tool_reference"`

                                - `name: string`

                          - `server_tool_results: optional BetaWebFetchURLSourceAll or BetaWebFetchURLSourceNone or BetaWebFetchURLSourceOnly or BetaWebFetchURLSourceExcept`

                            Which server tools' results contribute fetchable URLs: "all", "none", or an only or except list of server tool names from tools[]; only web_search and web_fetch results ever contribute.

                            - `BetaWebFetchURLSourceAll object`

                              The `url_sources` variant under which a source contributes in
                              full: every result of the tool filter's source, or all user input.

                            - `BetaWebFetchURLSourceNone object`

                              The `url_sources` variant under which a source contributes nothing:
                              no result of the tool filter's source, or no user input.

                            - `BetaWebFetchURLSourceOnly object`

                              The tool filter variant under which only the named tools' results
                              contribute.

                            - `BetaWebFetchURLSourceExcept object`

                              The tool filter variant under which every result but the named
                              tools' contributes.

                          - `user_input: optional BetaWebFetchURLSourceAll or BetaWebFetchURLSourceNone`

                            Whether URLs in user messages are fetchable: "all" or "none".

                            - `BetaWebFetchURLSourceAll object`

                              The `url_sources` variant under which a source contributes in
                              full: every result of the tool filter's source, or all user input.

                            - `BetaWebFetchURLSourceNone object`

                              The `url_sources` variant under which a source contributes nothing:
                              no result of the tool filter's source, or no user input.

                      - `BetaWebSearchTool20260209 object`

                        - `type: "web_search_20260209"`

                        - `name: "web_search"`

                          Name of the tool.

                          This is how the tool will be called by the model and in `tool_use` blocks.

                        - `allowed_callers: optional array of "direct" or "code_execution_20250825" or "code_execution_20260120" or "code_execution_20260521"`

                          - `"direct"`

                          - `"code_execution_20250825"`

                          - `"code_execution_20260120"`

                          - `"code_execution_20260521"`

                        - `allowed_domains: optional array of string or null`

                          If provided, only these domains will be included in results. Cannot be used alongside `blocked_domains`.

                        - `blocked_domains: optional array of string or null`

                          If provided, these domains will never appear in results. Cannot be used alongside `allowed_domains`.

                        - `cache_control: optional BetaCacheControlEphemeral or null`

                          Create a cache control breakpoint at this content block.

                        - `defer_loading: optional boolean`

                          If true, tool will not be included in initial system prompt. Only loaded when returned via tool_reference from tool search.

                        - `max_uses: optional number or null`

                          Maximum number of times the tool can be used in the API request.

                          minimum: 1

                        - `strict: optional boolean`

                          When true, guarantees schema validation on tool names and inputs

                        - `user_location: optional BetaUserLocation or null`

                          Parameters for the user's location. Used to provide more relevant search results.

                      - `BetaWebFetchTool20260209 object`

                        - `type: "web_fetch_20260209"`

                        - `name: "web_fetch"`

                          Name of the tool.

                          This is how the tool will be called by the model and in `tool_use` blocks.

                        - `allowed_callers: optional array of "direct" or "code_execution_20250825" or "code_execution_20260120" or "code_execution_20260521"`

                          - `"direct"`

                          - `"code_execution_20250825"`

                          - `"code_execution_20260120"`

                          - `"code_execution_20260521"`

                        - `allowed_domains: optional array of string or null`

                          List of domains to allow fetching from

                        - `blocked_domains: optional array of string or null`

                          List of domains to block fetching from

                        - `cache_control: optional BetaCacheControlEphemeral or null`

                          Create a cache control breakpoint at this content block.

                        - `citations: optional BetaCitationsConfigParam or null`

                          Citations configuration for fetched documents. Citations are disabled by default.

                        - `defer_loading: optional boolean`

                          If true, tool will not be included in initial system prompt. Only loaded when returned via tool_reference from tool search.

                        - `max_content_tokens: optional number or null`

                          Maximum number of tokens used by including web page text content in the context. The limit is approximate and does not apply to binary content such as PDFs.

                          minimum: 1

                        - `max_uses: optional number or null`

                          Maximum number of times the tool can be used in the API request.

                          minimum: 1

                        - `strict: optional boolean`

                          When true, guarantees schema validation on tool names and inputs

                        - `url_sources: optional BetaWebFetchURLSources or null`

                          Which sources contribute to the set of URLs the tool may fetch. Omitted means every source.

                      - `BetaWebFetchTool20260309 object`

                        Web fetch tool with use_cache parameter for bypassing cached content.

                        - `type: "web_fetch_20260309"`

                        - `name: "web_fetch"`

                          Name of the tool.

                          This is how the tool will be called by the model and in `tool_use` blocks.

                        - `allowed_callers: optional array of "direct" or "code_execution_20250825" or "code_execution_20260120" or "code_execution_20260521"`

                          - `"direct"`

                          - `"code_execution_20250825"`

                          - `"code_execution_20260120"`

                          - `"code_execution_20260521"`

                        - `allowed_domains: optional array of string or null`

                          List of domains to allow fetching from

                        - `blocked_domains: optional array of string or null`

                          List of domains to block fetching from

                        - `cache_control: optional BetaCacheControlEphemeral or null`

                          Create a cache control breakpoint at this content block.

                        - `citations: optional BetaCitationsConfigParam or null`

                          Citations configuration for fetched documents. Citations are disabled by default.

                        - `defer_loading: optional boolean`

                          If true, tool will not be included in initial system prompt. Only loaded when returned via tool_reference from tool search.

                        - `max_content_tokens: optional number or null`

                          Maximum number of tokens used by including web page text content in the context. The limit is approximate and does not apply to binary content such as PDFs.

                          minimum: 1

                        - `max_uses: optional number or null`

                          Maximum number of times the tool can be used in the API request.

                          minimum: 1

                        - `strict: optional boolean`

                          When true, guarantees schema validation on tool names and inputs

                        - `url_sources: optional BetaWebFetchURLSources or null`

                          Which sources contribute to the set of URLs the tool may fetch. Omitted means every source.

                        - `use_cache: optional boolean`

                          Whether to use cached content. Set to false to bypass the cache and fetch fresh content. Only set to false when the user explicitly requests fresh content or when fetching rapidly-changing sources.

                      - `BetaWebSearchTool20260318 object`

                        - `type: "web_search_20260318"`

                        - `name: "web_search"`

                          Name of the tool.

                          This is how the tool will be called by the model and in `tool_use` blocks.

                        - `allowed_callers: optional array of "direct" or "code_execution_20250825" or "code_execution_20260120" or "code_execution_20260521"`

                          - `"direct"`

                          - `"code_execution_20250825"`

                          - `"code_execution_20260120"`

                          - `"code_execution_20260521"`

                        - `allowed_domains: optional array of string or null`

                          If provided, only these domains will be included in results. Cannot be used alongside `blocked_domains`.

                        - `blocked_domains: optional array of string or null`

                          If provided, these domains will never appear in results. Cannot be used alongside `allowed_domains`.

                        - `cache_control: optional BetaCacheControlEphemeral or null`

                          Create a cache control breakpoint at this content block.

                        - `defer_loading: optional boolean`

                          If true, tool will not be included in initial system prompt. Only loaded when returned via tool_reference from tool search.

                        - `max_uses: optional number or null`

                          Maximum number of times the tool can be used in the API request.

                          minimum: 1

                        - `response_inclusion: optional "full" or "excluded"`

                          How this tool's result blocks appear in the API response when the result was consumed by a completed code_execution call in the same turn. 'full' returns the complete content (default). 'excluded' drops the nested server_tool_use and result block pair entirely. Results from direct calls, or from code_execution calls that paused before completing, are always returned in full so they can be sent back on the next turn.

                          - `"full"`

                          - `"excluded"`

                        - `strict: optional boolean`

                          When true, guarantees schema validation on tool names and inputs

                        - `user_location: optional BetaUserLocation or null`

                          Parameters for the user's location. Used to provide more relevant search results.

                      - `BetaWebFetchTool20260318 object`

                        - `type: "web_fetch_20260318"`

                        - `name: "web_fetch"`

                          Name of the tool.

                          This is how the tool will be called by the model and in `tool_use` blocks.

                        - `allowed_callers: optional array of "direct" or "code_execution_20250825" or "code_execution_20260120" or "code_execution_20260521"`

                          - `"direct"`

                          - `"code_execution_20250825"`

                          - `"code_execution_20260120"`

                          - `"code_execution_20260521"`

                        - `allowed_domains: optional array of string or null`

                          List of domains to allow fetching from

                        - `blocked_domains: optional array of string or null`

                          List of domains to block fetching from

                        - `cache_control: optional BetaCacheControlEphemeral or null`

                          Create a cache control breakpoint at this content block.

                        - `citations: optional BetaCitationsConfigParam or null`

                          Citations configuration for fetched documents. Citations are disabled by default.

                        - `defer_loading: optional boolean`

                          If true, tool will not be included in initial system prompt. Only loaded when returned via tool_reference from tool search.

                        - `max_content_tokens: optional number or null`

                          Maximum number of tokens used by including web page text content in the context. The limit is approximate and does not apply to binary content such as PDFs.

                          minimum: 1

                        - `max_uses: optional number or null`

                          Maximum number of times the tool can be used in the API request.

                          minimum: 1

                        - `response_inclusion: optional "full" or "excluded"`

                          How this tool's result blocks appear in the API response when the result was consumed by a completed code_execution call in the same turn. 'full' returns the complete content (default). 'excluded' drops the nested server_tool_use and result block pair entirely. Results from direct calls, or from code_execution calls that paused before completing, are always returned in full so they can be sent back on the next turn.

                          - `"full"`

                          - `"excluded"`

                        - `strict: optional boolean`

                          When true, guarantees schema validation on tool names and inputs

                        - `url_sources: optional BetaWebFetchURLSources or null`

                          Which sources contribute to the set of URLs the tool may fetch. Omitted means every source.

                        - `use_cache: optional boolean`

                          Whether to use cached content. Set to false to bypass the cache and fetch fresh content. Only set to false when the user explicitly requests fresh content or when fetching rapidly-changing sources.

                      - `BetaAdvisorTool20260301 object`

                        - `type: "advisor_20260301"`

                        - `model: Model`

                          The model that will complete your prompt.

                          See [models](https://docs.anthropic.com/en/docs/models-overview) for additional details and options.

                          - `"claude-opus-5-6"`

                            Powerful intelligence for coding, knowledge work, and long-running agents

                          - `"claude-sonnet-5-6"`

                            Efficient model for coding and agents

                          - `"claude-fable-5-2"`

                            Built for the most ambitious work in coding, enterprise workflows, and the sciences

                          - `"claude-mythos-5-2"`

                            Built for the most demanding cybersecurity and life sciences research, available through verification programs

                          - `"claude-haiku-5-5"`

                            Fastest model for high-volume, real-time tasks

                          - `"claude-sonnet-5-5"`

                            Efficient model for coding and agents

                          - `"claude-fable-5-1"`

                            Frontier intelligence for ambitious tasks across coding, scientific discovery, and enterprise workflows

                          - `"claude-opus-5-5"`

                            Powerful intelligence for coding, knowledge work, and long-running agents

                          - `"claude-mythos-5-1"`

                            Our most capable model for cybersecurity and biology research, available through trusted access programs

                          - `"claude-sonnet-5"`

                            Efficient model for coding and agents

                          - `"claude-fable-5"`

                            Next generation of intelligence for the hardest knowledge work and coding problems

                          - `"claude-mythos-5"`

                            Most capable model for cybersecurity and biology research

                          - `"claude-opus-5"`

                            Powerful intelligence for long-running agents and coding

                          - `"claude-opus-4-8"`

                            Powerful intelligence for long-running agents and coding

                          - `"claude-opus-4-7"`

                            Powerful intelligence for long-running agents and coding

                          - `"claude-opus-4-6"`

                            Powerful intelligence for long-running agents and coding

                          - `"claude-sonnet-4-6"`

                            Best combination of speed and intelligence

                          - `"claude-haiku-4-5"`

                          - `"claude-haiku-4-5-20251001"`

                          - `"claude-opus-4-5"`

                            **Deprecated**: Will reach end-of-life on January 22, 2027. Please migrate to claude-opus-5-5. Visit https://docs.anthropic.com/en/docs/resources/model-deprecations for more information.

                            Powerful intelligence for long-running agents and coding

                          - `"claude-opus-4-5-20251101"`

                            **Deprecated**: Will reach end-of-life on January 22, 2027. Please migrate to claude-opus-5-5. Visit https://docs.anthropic.com/en/docs/resources/model-deprecations for more information.

                            Powerful intelligence for long-running agents and coding

                          - `string`

                        - `name: "advisor"`

                          Name of the tool.

                          This is how the tool will be called by the model and in `tool_use` blocks.

                        - `allowed_callers: optional array of "direct" or "code_execution_20250825" or "code_execution_20260120" or "code_execution_20260521"`

                          - `"direct"`

                          - `"code_execution_20250825"`

                          - `"code_execution_20260120"`

                          - `"code_execution_20260521"`

                        - `cache_control: optional BetaCacheControlEphemeral or null`

                          Create a cache control breakpoint at this content block.

                        - `caching: optional BetaCacheControlEphemeral or null`

                          Caching for the advisor's own prompt. When set, each advisor call writes a cache entry at the given TTL so subsequent calls in the same conversation read the stable prefix. When omitted, the advisor prompt is not cached.

                        - `defer_loading: optional boolean`

                          If true, tool will not be included in initial system prompt. Only loaded when returned via tool_reference from tool search.

                        - `max_tokens: optional number or null`

                          Bounds the advisor's total output (thinking + text) per call. When the advisor hits this cap, the returned advisor_result or advisor_redacted_result block carries stop_reason='max_tokens', and a truncation note is appended to the advice text the worker model sees (inside the encrypted blob in redacted mode). When set, the API also passes the advisor its remaining-token budget, so the advisor shapes its output toward the cap. When omitted, the advisor model's default output cap applies and the API doesn't pass a budget.

                          minimum: 1024

                        - `max_uses: optional number or null`

                          Maximum number of times the tool can be used in the API request.

                          minimum: 1

                        - `strict: optional boolean`

                          When true, guarantees schema validation on tool names and inputs

                      - `BetaToolSearchToolBM25_20251119 object`

                        - `type: "tool_search_tool_bm25_20251119" or "tool_search_tool_bm25"`

                          - `"tool_search_tool_bm25_20251119"`

                          - `"tool_search_tool_bm25"`

                        - `name: "tool_search_tool_bm25"`

                          Name of the tool.

                          This is how the tool will be called by the model and in `tool_use` blocks.

                        - `allowed_callers: optional array of "direct" or "code_execution_20250825" or "code_execution_20260120" or "code_execution_20260521"`

                          - `"direct"`

                          - `"code_execution_20250825"`

                          - `"code_execution_20260120"`

                          - `"code_execution_20260521"`

                        - `cache_control: optional BetaCacheControlEphemeral or null`

                          Create a cache control breakpoint at this content block.

                        - `defer_loading: optional boolean`

                          If true, tool will not be included in initial system prompt. Only loaded when returned via tool_reference from tool search.

                        - `strict: optional boolean`

                          When true, guarantees schema validation on tool names and inputs

                      - `BetaToolSearchToolRegex20251119 object`

                        - `type: "tool_search_tool_regex_20251119" or "tool_search_tool_regex"`

                          - `"tool_search_tool_regex_20251119"`

                          - `"tool_search_tool_regex"`

                        - `name: "tool_search_tool_regex"`

                          Name of the tool.

                          This is how the tool will be called by the model and in `tool_use` blocks.

                        - `allowed_callers: optional array of "direct" or "code_execution_20250825" or "code_execution_20260120" or "code_execution_20260521"`

                          - `"direct"`

                          - `"code_execution_20250825"`

                          - `"code_execution_20260120"`

                          - `"code_execution_20260521"`

                        - `cache_control: optional BetaCacheControlEphemeral or null`

                          Create a cache control breakpoint at this content block.

                        - `defer_loading: optional boolean`

                          If true, tool will not be included in initial system prompt. Only loaded when returned via tool_reference from tool search.

                        - `strict: optional boolean`

                          When true, guarantees schema validation on tool names and inputs

                      - `BetaMCPToolset object`

                        Configuration for a group of tools from an MCP server.

                        Allows configuring enabled status and defer_loading for all tools
                        from an MCP server, with optional per-tool overrides.

                        - `type: "mcp_toolset"`

                        - `mcp_server_name: string`

                          Name of the MCP server to configure tools for

                          minLength: 1, maxLength: 255

                        - `cache_control: optional BetaCacheControlEphemeral or null`

                          Create a cache control breakpoint at this content block.

                        - `configs: optional map[BetaMCPToolConfig] or null`

                          Configuration overrides for specific tools, keyed by tool name

                          - `defer_loading: optional boolean`

                          - `enabled: optional boolean`

                        - `default_config: optional BetaMCPToolDefaultConfig`

                          Default configuration applied to all tools from this server

                          - `defer_loading: optional boolean`

                          - `enabled: optional boolean`

                        - `tools: optional array of BetaMCPToolParam or null`

                          The server's tool listing, pinned: when present, the server is not asked for its tools before sampling and exactly these entries, with `default_config` and `configs` applied, are the toolset's tools. Copy it from the `mcp_tool_listing` block of an earlier response.

                          - `input_schema: map[unknown]`

                            The tool's input schema as the MCP server lists it, verbatim.

                          - `name: string`

                            The tool's name as the MCP server lists it (not prefixed with the server name).

                            minLength: 1

                          - `description: optional string or null`

                            The tool's description as the MCP server lists it.

                      - `BetaWaitTool20261101 object`

                        The tool that the model calls when it has nothing to do until a running
                        tool call has a result.

                        Declare it from the first request of a conversation, so that `tools` does not
                        change midway. A request must declare it once `messages` holds a `tool_result`
                        whose `status` is `running`, or a later result for the same call.

                        The API does not wait. After a `wait` call, send your next request when a
                        result is ready, or when any `timeout_seconds` in the `wait` call's input or
                        your `max_wait_seconds` has passed. In that request, answer the `wait` call
                        with a `tool_result` of its own, and send each ready result as a `tool_result`
                        with the `tool_use_id` of the call that it belongs to.

                        - `type: "wait_20261101"`

                        - `name: "wait"`

                          Name of the tool.

                          This is how the tool will be called by the model and in `tool_use` blocks.

                        - `cache_control: optional BetaCacheControlEphemeral or null`

                          Create a cache control breakpoint at this content block.

                        - `max_wait_seconds: optional number`

                          The longest that one wait may last, in seconds. The model is told this limit. The API does not enforce it, so your code must end the wait.

                          minimum: 1, maximum: 86400

              - `BetaResponseToolRemovalBlock object`

                An entry of a `compaction` block's `tool_changes`: a tool of the
                request's `tools` (or an MCP tool or toolset) that the compacted range
                withdrew. Send it back unchanged.

                - `type: "tool_removal"`

                  default: tool_removal

                - `tool: BetaResponseToolChangeToolReference or BetaResponseToolChangeMCPToolReference or BetaResponseToolChangeMCPToolsetReference`

                  A reference to the withdrawn `tools` entry, MCP tool or MCP toolset.

                  - `BetaResponseToolChangeToolReference object`

                    Reference to a single tool, by the name the model uses to call it, as
                    a `compaction` block's `tool_changes` entry reports it: a tool
                    declared in `tools` or defined by an earlier `tool_addition` block.
                    Send it back unchanged with the block.

                  - `BetaResponseToolChangeMCPToolReference object`

                    Reference to a single MCP tool, by its server and its name on that
                    server, as a `compaction` block's `tool_changes` entry reports it.
                    Send it back unchanged with the block.

                  - `BetaResponseToolChangeMCPToolsetReference object`

                    Reference to every tool in the named MCP server's toolset, as a
                    `compaction` block's `tool_changes` entry reports it. Send it back
                    unchanged with the block.

          - `BetaFallbackBlock object`

            Marks the point in `content` where one model's output gives way to the next.

            One block appears per hop where a preceding model actually ran this turn and
            declined. A turn where no preceding model ran and declined has no such
            boundary and carries no block — the signal for whether a fallback model
            served the response is the presence of a `fallback_message` entry in
            `usage.iterations`, not this block.

            The block is treated like a server-tool content block for streaming: it
            arrives via the standard `content_block_start` / `content_block_stop`
            pair and carries no deltas.

            - `type: "fallback"`

              default: fallback

            - `from: BetaFallbackInfo`

              The model whose output ends at this point — the model that declined at this hop. When the declining hop is the requested model, its `model` echoes the top-level `model` string the caller sent (alias or canonical); when the declining hop is a fallback model, its `model` is that model's canonical id.

              - `model: Model`

                The model that will complete your prompt.

                See [models](https://docs.anthropic.com/en/docs/models-overview) for additional details and options.

            - `to: BetaFallbackInfo`

              The fallback model producing the content that follows this block. Its `model` is always the canonical id.

            - `trigger: BetaFallbackRefusalTrigger`

              What caused the `from` model to hand over at this hop.

              - `type: "refusal"`

                default: refusal

              - `category: "cyber" or "bio" or "frontier_llm" or 3 more or null`

                The policy category that triggered the `from` model's refusal at this hop. `null` when the refusal doesn't map to a named category. Same vocabulary as `stop_details.category`.

                - `"cyber"`

                  The request could enable cyber harm, such as malware or exploit development. Benign cybersecurity work can also trigger this category.

                - `"bio"`

                  The request could enable biological harm, such as dangerous lab methods. Beneficial life sciences work can also trigger this category.

                - `"frontier_llm"`

                  The request may involve work that could speed up frontier AI development. Adjacent AI research work can also trigger this category.

                - `"reasoning_extraction"`

                  The request asks the model to reproduce its internal reasoning in the response text. To get reasoning in a structured form instead, use [adaptive thinking](https://platform.claude.com/docs/en/build-with-claude/adaptive-thinking?sdk=http).

                - `"general_harms"`

                  The request could be related to an area that was determined as harmful. Benign work might sometimes trigger this category.

                - `"cryptanalysis"`

                  The request could help with research aimed at breaking widely used cryptography deployed in real-world systems, including legacy or deprecated schemes, or at solving the math problems that this cryptography relies on. Benign math and cybersecurity work can also trigger this category.

          - `BetaMCPToolListingBlock object`

            The tool listing the server fetched from an MCP server while producing
            this response. Send the assistant message back unchanged, this block
            included, so later requests use this listing instead of asking the MCP
            server again.

            - `type: "mcp_tool_listing"`

              default: mcp_tool_listing

            - `mcp_server_name: string`

            - `tools: array of BetaMCPTool`

              - `input_schema: map[unknown]`

              - `name: string`

              - `description: optional string`

        - `context_management: BetaContextManagementResponse or null`

          Context management response.

          Information about context management strategies applied during the request.

          - `applied_edits: array of BetaClearToolUses20250919EditResponse or BetaClearThinking20251015EditResponse`

            List of context management edits that were applied.

            - `BetaClearToolUses20250919EditResponse object`

              - `type: "clear_tool_uses_20250919"`

                The type of context management edit applied.

                default: clear_tool_uses_20250919

              - `cleared_input_tokens: number`

                Number of input tokens cleared by this edit.

                minimum: 0

              - `cleared_tool_uses: number`

                Number of tool uses that were cleared.

                minimum: 0

            - `BetaClearThinking20251015EditResponse object`

              - `type: "clear_thinking_20251015"`

                The type of context management edit applied.

                default: clear_thinking_20251015

              - `cleared_input_tokens: number`

                Number of input tokens cleared by this edit.

                minimum: 0

              - `cleared_thinking_turns: number`

                Number of thinking turns that were cleared.

                minimum: 0

        - `diagnostics: BetaDiagnostics or null`

          Request-level diagnostics. `null` when the request did not supply `diagnostics`, or when it did and no prompt-cache divergence was detected.

          - `cache_miss_reason: BetaCacheMissReason or null`

            Explains why the prompt cache could not fully reuse the prefix from the request identified by `diagnostics.previous_message_id`. `null` means diagnosis is still pending — the response was serialized before the background comparison completed.

            - `BetaCacheMissModelChanged object`

              A `cache_miss_reason` for a request whose `model` or `speed` differs from the previous request's.

              See the [cache diagnostics guide](https://platform.claude.com/docs/en/build-with-claude/cache-diagnostics?sdk=http#cache-miss-reason-types) to learn what to change for each reason.

              - `type: "model_changed"`

                default: model_changed

              - `cache_missed_input_tokens: number`

                Approximate number of input tokens that would have been read from cache had the prefix matched the previous request.

            - `BetaCacheMissSystemChanged object`

              A `cache_miss_reason` for a request whose `system` differs from the previous request's.

              See the [cache diagnostics guide](https://platform.claude.com/docs/en/build-with-claude/cache-diagnostics?sdk=http#cache-miss-reason-types) to learn what to change for each reason.

              - `type: "system_changed"`

                default: system_changed

              - `cache_missed_input_tokens: number`

                Approximate number of input tokens that would have been read from cache had the prefix matched the previous request.

            - `BetaCacheMissToolsChanged object`

              A `cache_miss_reason` for a request whose `tools` differ from the previous request's, for example because tools were added, removed, or reordered.

              See the [cache diagnostics guide](https://platform.claude.com/docs/en/build-with-claude/cache-diagnostics?sdk=http#cache-miss-reason-types) to learn what to change for each reason.

              - `type: "tools_changed"`

                default: tools_changed

              - `cache_missed_input_tokens: number`

                Approximate number of input tokens that would have been read from cache had the prefix matched the previous request.

            - `BetaCacheMissMessagesChanged object`

              A `cache_miss_reason` for a request whose `messages` differ from the previous request's in an earlier entry, instead of only having entries appended. The `model`, `system`, and `tools` match.

              See the [cache diagnostics guide](https://platform.claude.com/docs/en/build-with-claude/cache-diagnostics?sdk=http#cache-miss-reason-types) to learn what to change for each reason.

              - `type: "messages_changed"`

                default: messages_changed

              - `cache_missed_input_tokens: number`

                Approximate number of input tokens that would have been read from cache had the prefix matched the previous request.

            - `BetaCacheMissPreviousMessageNotFound object`

              A `cache_miss_reason` for when the API doesn't have a stored record of the request that `diagnostics.previous_message_id` references.

              This doesn't mean that this request changed.

              See the [cache diagnostics guide](https://platform.claude.com/docs/en/build-with-claude/cache-diagnostics?sdk=http#cache-miss-reason-types) to learn what to change for each reason.

              - `type: "previous_message_not_found"`

                default: previous_message_not_found

            - `BetaCacheMissUnavailable object`

              A `cache_miss_reason` for when the API can't give a diagnosis. The request itself was processed normally.

              This includes a request whose `model`, `system`, and `tools` match the previous request's but whose other prompt-affecting parameters, such as `thinking` or `tool_choice`, differ.

              See the [cache diagnostics guide](https://platform.claude.com/docs/en/build-with-claude/cache-diagnostics?sdk=http#cache-miss-reason-types) to learn what to change for each reason.

              - `type: "unavailable"`

                default: unavailable

        - `model: Model`

          The model that will complete your prompt.

          See [models](https://docs.anthropic.com/en/docs/models-overview) for additional details and options.

        - `role: "assistant"`

          Conversational role of the generated message.

          This will always be `"assistant"`.

          default: assistant

        - `stop_details: BetaStopDetails or null`

          Structured information about why model output stopped.

          This is `null` when the `stop_reason` has no additional detail to report.

          - `BetaRefusalStopDetails object`

            Structured information about a refusal.

            - `type: "refusal"`

              default: refusal

            - `category: "cyber" or "bio" or "frontier_llm" or 3 more or null`

              The policy category that triggered the refusal.

              `null` when the refusal doesn't map to a named category.

              - `"cyber"`

                The request could enable cyber harm, such as malware or exploit development. Benign cybersecurity work can also trigger this category.

              - `"bio"`

                The request could enable biological harm, such as dangerous lab methods. Beneficial life sciences work can also trigger this category.

              - `"frontier_llm"`

                The request may involve work that could speed up frontier AI development. Adjacent AI research work can also trigger this category.

              - `"reasoning_extraction"`

                The request asks the model to reproduce its internal reasoning in the response text. To get reasoning in a structured form instead, use [adaptive thinking](https://platform.claude.com/docs/en/build-with-claude/adaptive-thinking?sdk=http).

              - `"general_harms"`

                The request could be related to an area that was determined as harmful. Benign work might sometimes trigger this category.

              - `"cryptanalysis"`

                The request could help with research aimed at breaking widely used cryptography deployed in real-world systems, including legacy or deprecated schemes, or at solving the math problems that this cryptography relies on. Benign math and cybersecurity work can also trigger this category.

            - `explanation: string or null`

              Human-readable explanation of the refusal.

              This text is not guaranteed to be stable. `null` when no explanation is available for the category.

            - `fallback_credit_token: string or null`

              Opaque code that refunds the cache-miss cost when retrying this refused
              request on the fallback model. Pass it as `fallback_credit_token` on the
              retry request. Expires 5 minutes after the refusal.

              The retry is sent either with the same request body (`system`, `messages`,
              `tools`, and other render-shaping fields), or with the same body plus one
              appended `assistant` message whose content is the partial text (with any
              trailing whitespace stripped from the final text block) and paired
              server-tool blocks from this refusal — which also authorizes that
              appended turn as an assistant-prefill continuation on models that otherwise
              disallow prefill. A token minted mid-server-tool-loop whose partial content
              was continuable may only be redeemed the second way — if a same-body retry
              is rejected with a 400 saying the token must be redeemed by continuing the
              partial response, retry the second way instead. Either way: same workspace,
              same platform; a mismatch is a 400. Resending a token for an already-warm
              prefix is permitted but yields no additional credit.

              `null` when the refused model isn't eligible for a fallback credit.

            - `fallback_has_prefill_claim: boolean or null`

              Whether the accompanying `fallback_credit_token` may be redeemed with the
              appended-assistant retry form. Only set when `fallback_credit_token` is
              present.

              `true`: retry by resending the same request body plus one appended
              `assistant` message whose content is this response's `content` with any
              trailing whitespace stripped from the final text block and unpaired
              `tool_use` blocks omitted (the same appended-turn shape described on
              `fallback_credit_token`), with the token attached. `false`: retry by
              resending the original request body unchanged, with the token attached —
              the appended-assistant form is not available for this refusal (no
              continuable partial content, or the request uses `output_format` or a
              `tool_choice` that forces tool use). One exception: when the request used
              `output_format` or a forced `tool_choice` and the refusal arrived after
              server tools (including MCP connector tools) had already executed, the
              token may not be redeemable by either retry form; if the exact-body retry
              is then rejected with a 400 saying the token must be redeemed by
              continuing the partial response, discard the token and retry without it.

              Advisory: if an appended-assistant retry is rejected with a 400 despite
              `true`, fall back to resending the original request body with the token.

            - `recommended_model: string or null`

              The server's suggested retry target for this refusal. Populated when a fallback attempt could not be made (the fallback model's rate limit was exhausted, or it was overloaded); names the fallback model the caller can retry directly. Null otherwise.

            - `resumption: BetaRefusalStopDetailsResumption or null`

              Whether another model can take over the turn with a token. `null` when the request does not enable `resumption`. When it is set, `fallback_credit_token` and `fallback_has_prefill_claim` are `null`.

              - `BetaResumptionAvailableOnOtherModel object`

                This refusal has a token for another model.

                - `type: "available_on_other_model"`

                  default: available_on_other_model

                - `token: string`

                  Opaque token that lets another model take over the turn. Send the request again with `model` set to a permitted fallback target of the model that refused, without `fallbacks`, and with `resumption` set to `{"type": "enabled", "token": "..."}`, using this value as the token. To continue the turn, end `messages` in all of the complete blocks of the turn. To start again, send none of them. The token expires 5 minutes after the refusal.

              - `BetaResumptionUnavailable object`

                This stop has no token.

                - `type: "unavailable"`

                  default: unavailable

          - `BetaPauseStopDetails object`

            The server paused the turn. The caller continues it by sending the request again with the response's content at the end of `messages` in an `assistant` message. That request also sends the token, or disables `resumption`.

            - `type: "pause_turn"`

              default: pause_turn

            - `resumption: BetaStopDetailsResumption`

              Whether this stop has a token.

              - `BetaResumptionAvailable object`

                This stop has a token.

                - `type: "available"`

                  default: available

                - `token: string`

                  Opaque token that continues the turn. Send the request again with the response's content at the end of `messages` in an `assistant` message, and `resumption` set to `{"type": "enabled", "token": "..."}`, using this value as the token.

                  Store the token and send it back unchanged, within 24 hours. It can be far larger than the rest of the response, and its size and encoding can change.

              - `BetaResumptionUnavailable object`

                This stop has no token.

          - `BetaMaxTokensStopDetails object`

            The response reached `max_tokens`.

            - `type: "max_tokens"`

              default: max_tokens

            - `resumption: BetaStopDetailsResumption`

              Whether this stop has a token.

          - `BetaServerTimeoutStopDetails object`

            The response reached the server timeout.

            - `type: "server_timeout"`

              default: server_timeout

            - `resumption: BetaStopDetailsResumption`

              Whether this stop has a token.

          - `BetaEndTurnStopDetails object`

            The model reached a natural stopping point.

            - `type: "end_turn"`

              default: end_turn

          - `BetaToolUseStopDetails object`

            The model called one or more tools.

            - `type: "tool_use"`

              default: tool_use

          - `BetaStopSequenceStopDetails object`

            The model wrote a stop sequence.

            - `type: "stop_sequence"`

              default: stop_sequence

          - `BetaCompactionStopDetails object`

            The server compacted the conversation.

            - `type: "compaction"`

              default: compaction

          - `BetaModelContextWindowExceededStopDetails object`

            The turn filled the model's context window.

            - `type: "model_context_window_exceeded"`

              default: model_context_window_exceeded

          - `BetaSchemaEnforcementFailedStopDetails object`

            The model's output didn't match your schema.

            - `type: "schema_enforcement_failed"`

              default: schema_enforcement_failed

        - `stop_reason: BetaStopReason or null`

          The reason the response stopped.

          Possible values:

          * `"end_turn"`: The model reached a natural stopping point.
          * `"max_tokens"`: The response reached your `max_tokens` limit or the model's maximum.
          * `"stop_sequence"`: The model generated one of your `stop_sequences`.
          * `"tool_use"`: The model called one or more tools.
          * `"pause_turn"`: The API paused a long-running turn. To continue, send the response back as-is in another request.
          * `"refusal"`: Streaming classifiers intervened to handle a possible policy violation.
          * `"model_context_window_exceeded"`: The model reached its context window limit.
          * `"schema_enforcement_failed"`: The model's output didn't match the schema of your output format or strict tool. Discard the response, and don't run its tool calls.

          This value is null only in the `message_start` event of a streaming response.

          - `"end_turn"`

          - `"max_tokens"`

          - `"stop_sequence"`

          - `"tool_use"`

          - `"pause_turn"`

          - `"server_timeout"`

          - `"compaction"`

          - `"refusal"`

          - `"model_context_window_exceeded"`

          - `"schema_enforcement_failed"`

        - `stop_sequence: string or null`

          Which custom stop sequence was generated, if any.

          This value will be a non-null string if one of your custom stop sequences was generated.

        - `usage: BetaUsage`

          Billing and rate-limit usage.

          Anthropic's API bills and rate-limits by token counts, as tokens represent the underlying cost to our systems.

          Under the hood, the API transforms requests into a format suitable for the model. The model's output then goes through a parsing stage before becoming an API response. As a result, the token counts in `usage` will not match one-to-one with the exact visible content of an API request or response.

          For example, `output_tokens` will be non-zero, even for an empty string response from Claude.

          Total input tokens in a request is the summation of `input_tokens`, `cache_creation_input_tokens`, and `cache_read_input_tokens`.

          - `cache_creation: BetaCacheCreation or null`

            Breakdown of cached tokens by TTL

            - `ephemeral_1h_input_tokens: number`

              The number of input tokens used to create the 1 hour cache entry.

              default: 0, minimum: 0

            - `ephemeral_5m_input_tokens: number`

              The number of input tokens used to create the 5 minute cache entry.

              default: 0, minimum: 0

          - `cache_creation_input_tokens: number or null`

            The number of input tokens used to create the cache entry.

            minimum: 0

          - `cache_read_input_tokens: number or null`

            The number of input tokens read from the cache.

            minimum: 0

          - `fallback_credit: BetaFallbackCreditUsage or null`

            Outcome of the `fallback_credit_token` presented on this request.

            Present on every response to a non-batch request that carried a
            `fallback_credit_token`, in either redemption mode; absent otherwise (batch
            items accept and ignore the token and carry no outcome object).

            - `status: BetaFallbackCreditRedeemed or BetaFallbackCreditNotApplied`

              Whether the fallback-credit reprice was applied to this response's billing.

              A union discriminated on `type`. `redeemed`: the retry is billed as if
              the conversation had been on the retry model all along — including when the
              resulting shift is zero because there was nothing to move. `not_applied`:
              no reprice was applied; the arm's `reason` says why.

              - `BetaFallbackCreditRedeemed object`

                The reprice was applied: the retry is billed as if the conversation
                had been on the retry model all along.

                - `type: "redeemed"`

                  default: redeemed

              - `BetaFallbackCreditNotApplied object`

                No reprice was applied; `reason` says why.

                - `type: "not_applied"`

                  default: not_applied

                - `reason: "body_mismatch" or "continuation_excluded" or "continuation_only" or 9 more`

                  Why the reprice was not applied.

                  A closed enum; additions to the redemption-check vocabulary arrive as
                  deliberate schema updates.

                  - `"body_mismatch"`

                  - `"continuation_excluded"`

                  - `"continuation_only"`

                  - `"expired"`

                  - `"invalid_target_model"`

                  - `"not_enabled"`

                  - `"reprice_unavailable"`

                  - `"temporarily_unavailable"`

                  - `"variant_fields_present"`

                  - `"wrong_organization"`

                  - `"wrong_platform"`

                  - `"wrong_workspace"`

                - `remove_to_redeem: optional array of string or null`

                  Request fields to remove before retrying, so the retry can redeem this
                  token.

                  Present exactly when `reason` is `variant_fields_present` — never null,
                  never an empty array; absent otherwise. Fields are named only from your own request, and only after
                  the sealed variant hash matched. A served best-effort retry has already
                  been billed at normal price; nothing redeems retroactively, but a corrected
                  re-send inside the token's five-minute window can still redeem.

          - `inference_geo: string or null`

            The geographic region where inference was performed for this request.

          - `input_tokens: number`

            The number of input tokens which were used.

            minimum: 0

          - `iterations: BetaIterationsUsage or null`

            Per-iteration token usage breakdown.

            Each entry represents one sampling iteration, with its own input/output token counts and cache statistics, discriminated by `type`. For `message` entries (model sampling iterations, such as the turns of a server-side tool use loop), this allows you to:

            - Calculate the context window size from the last `message` entry
            - Understand token accumulation across server-side tool use loops

            A `compaction` entry reports the token usage of the compaction operation itself — the server-side request that summarizes the context being closed — NOT the size of the context that was compacted away, and its token counts can be much smaller than that closed context (for example, a compaction that closes a ~200k-token context can report only a few thousand tokens). Do not derive the context window size from a `compaction` entry, even when it is the last entry. A `compaction` entry's tokens are not included in the top-level `usage` fields. When an input-token trigger is in effect (the default — 150,000 tokens unless configured otherwise), each `compaction` entry closes a context that had reached at least that threshold, though the context can exceed it by the final iteration's output and tool results.

            - `BetaMessageIterationUsage object`

              Token usage for a sampling iteration.

              - `type: "message"`

                Usage for a sampling iteration

                default: message

              - `cache_creation: BetaCacheCreation or null`

                Breakdown of cached tokens by TTL

              - `cache_creation_input_tokens: number`

                The number of input tokens used to create the cache entry.

                default: 0, minimum: 0

              - `cache_read_input_tokens: number`

                The number of input tokens read from the cache.

                default: 0, minimum: 0

              - `input_tokens: number`

                The number of input tokens which were used.

                minimum: 0

              - `model: Model or null`

                The model that will complete your prompt.

                See [models](https://docs.anthropic.com/en/docs/models-overview) for additional details and options.

              - `output_tokens: number`

                The number of output tokens which were used.

                minimum: 0

            - `BetaCompactionIterationUsage object`

              Token usage for a compaction iteration.

              - `type: "compaction"`

                Usage for a compaction iteration

                default: compaction

              - `cache_creation: BetaCacheCreation or null`

                Breakdown of cached tokens by TTL

              - `cache_creation_input_tokens: number`

                The number of input tokens used to create the cache entry.

                default: 0, minimum: 0

              - `cache_read_input_tokens: number`

                The number of input tokens read from the cache.

                default: 0, minimum: 0

              - `input_tokens: number`

                The number of input tokens which were used.

                minimum: 0

              - `output_tokens: number`

                The number of output tokens which were used.

                minimum: 0

            - `BetaAdvisorMessageIterationUsage object`

              Token usage for an advisor sub-inference iteration.

              - `type: "advisor_message"`

                Usage for an advisor sub-inference iteration

                default: advisor_message

              - `cache_creation: BetaCacheCreation or null`

                Breakdown of cached tokens by TTL

              - `cache_creation_input_tokens: number`

                The number of input tokens used to create the cache entry.

                default: 0, minimum: 0

              - `cache_read_input_tokens: number`

                The number of input tokens read from the cache.

                default: 0, minimum: 0

              - `input_tokens: number`

                The number of input tokens which were used.

                minimum: 0

              - `model: Model`

                The model that will complete your prompt.

                See [models](https://docs.anthropic.com/en/docs/models-overview) for additional details and options.

              - `output_tokens: number`

                The number of output tokens which were used.

                minimum: 0

            - `BetaFallbackMessageIterationUsage object`

              Token usage for the fallback-model attempt of a server-side fallback request.

              The terminal entry of a fallback-served turn: when a fallback hop's
              output is the returned message, the entry for the iteration that
              completed it carries this type in place of `message`. A declined hop
              and the serving hop's earlier tool-loop iterations produce `message`
              entries. Whether a fallback model served the response is signalled by
              the presence of this entry in `usage.iterations`.

              - `type: "fallback_message"`

                Usage for the fallback-model attempt that served the response

                default: fallback_message

              - `cache_creation: BetaCacheCreation or null`

                Breakdown of cached tokens by TTL

              - `cache_creation_input_tokens: number`

                The number of input tokens used to create the cache entry.

                default: 0, minimum: 0

              - `cache_read_input_tokens: number`

                The number of input tokens read from the cache.

                default: 0, minimum: 0

              - `input_tokens: number`

                The number of input tokens which were used.

                minimum: 0

              - `model: Model`

                The model that will complete your prompt.

                See [models](https://docs.anthropic.com/en/docs/models-overview) for additional details and options.

              - `output_tokens: number`

                The number of output tokens which were used.

                minimum: 0

          - `output_tokens: number`

            The number of output tokens which were used.

            minimum: 0

          - `output_tokens_details: BetaOutputTokensDetails or null`

            Breakdown of output tokens by category.

            `output_tokens` remains the inclusive, authoritative total used for billing.
            This object provides a read-only decomposition for observability — for example,
            how many of the billed output tokens were spent on internal reasoning that may
            have been summarized before being returned to you.

            - `thinking_tokens: number`

              Number of output tokens the model generated as internal reasoning, including
              the thinking-block delimiter tokens.

              Reflects the raw reasoning the model produced, not the (possibly shorter)
              summarized thinking text returned in the response body. It may differ from the model's exact
              generation count by a small number of tokens. Always ≤ `output_tokens`;
              `output_tokens - thinking_tokens` approximates the non-reasoning output.

              default: 0, minimum: 0

          - `server_tool_use: BetaServerToolUsage or null`

            The number of server tool requests.

            - `web_fetch_requests: number`

              The number of web fetch tool requests.

              default: 0, minimum: 0

            - `web_search_requests: number`

              The number of web search tool requests.

              default: 0, minimum: 0

          - `service_tier: "standard" or "priority" or "batch" or null`

            If the request used the priority, standard, or batch tier.

            - `"standard"`

            - `"priority"`

            - `"batch"`

          - `speed: "standard" or "fast" or null`

            The inference speed mode used for this request.

            - `"standard"`

            - `"fast"`

        - `incomplete_content: optional array of BetaIncompleteContentBlock`

          The block that was left out of `content` because the response stopped before the block finished. `[]` when no block was left out or the block is not shown, and in `message_start`: a streaming client builds the list from the block that closes with `incomplete: true`. Do not send an item back in a request.

          - `BetaIncompleteTextBlock object`

            - `type: "incomplete_text"`

              default: incomplete_text

            - `citations: array of BetaTextCitation or null`

              - `BetaCitationCharLocation object`

              - `BetaCitationPageLocation object`

              - `BetaCitationContentBlockLocation object`

              - `BetaCitationsWebSearchResultLocation object`

              - `BetaCitationSearchResultLocation object`

            - `text: string`

          - `BetaIncompleteThinkingBlock object`

            - `type: "incomplete_thinking"`

              default: incomplete_thinking

            - `thinking: string`

          - `BetaIncompleteToolUseBlock object`

            - `type: "incomplete_tool_use"`

              default: incomplete_tool_use

            - `name: string`

            - `partial_json: string`

              The input so far. It can be empty, and it can be invalid JSON.

            - `tool_use_id: string`

            - `toolset_name: string or null`

            - `caller: optional BetaToolUseCaller`

              Which party invoked the tool call: the model directly, or a server tool on its behalf.

              - `BetaDirectCaller object`

                Tool invocation directly from the model.

              - `BetaServerToolCaller object`

                Tool invocation generated by a server-side tool.

              - `BetaServerToolCaller20260120 object`

          - `BetaIncompleteServerToolUseBlock object`

            - `type: "incomplete_server_tool_use"`

              default: incomplete_server_tool_use

            - `name: string`

            - `partial_json: string`

              The input so far. It can be empty, and it can be invalid JSON.

            - `tool_use_id: string`

            - `caller: optional BetaToolUseCaller`

              Which party invoked the tool call: the model directly, or a server tool on its behalf.

          - `BetaIncompleteMCPToolUseBlock object`

            - `type: "incomplete_mcp_tool_use"`

              default: incomplete_mcp_tool_use

            - `name: string`

            - `partial_json: string`

              The input so far. It can be empty, and it can be invalid JSON.

            - `server_name: string`

            - `tool_use_id: string`

        - `input_transformations: optional array of BetaInputTransformation or null`

          Changes the API made to the request's input before showing it to the model,
          and blocks that failed a binding check but were left unchanged: one entry per
          block, in request order. Two entry types today. `thinking_dropped` — a
          `thinking`, `redacted_thinking` or `connector_text` block from the request's
          `messages` that was removed from the prompt instead of being shown to the
          model because it failed a binding check. `thinking_mismatch_allowed` — a
          `thinking` or `redacted_thinking` block that failed the conversation check
          (the conversation before it differs from the one it was created in, or it
          carries no record of one on a model that requires it) and was shown to the
          model all the same, because that check is not enforced for this request.
          More entry types may be added over time; ignore types you do not recognize.

          Requires `anthropic-beta: thinking-binding-controls-2026-08-01`. With this
          header, models that support extended thinking always return this array, even
          if it's empty (`[]`). Without the header, the API can still remove blocks but
          won't report them. Removed blocks don't count toward `usage.input_tokens`;
          blocks left in place do. When streaming, the array arrives in `message_start`.
          If a `message_delta` event sends the array again, use the last copy. After a
          mid-stream server-side model fallback, that copy lists the entries for the
          model that served the response.

          - `BetaThinkingDroppedInputTransformation object`

            - `type: "thinking_dropped"`

              Always `thinking_dropped` for this entry type.

              default: thinking_dropped

            - `path: string`

              Where the removed block was in your request, as `messages.{i}.content.{j}`:
              `i` indexes the `messages` array you sent and `j` that message's `content`
              array — the same form error messages use.

            - `reason: "model_binding_mismatch" or "prefix_binding_mismatch" or "organization_binding_mismatch" or "end_user_binding_mismatch"`

              Which binding check removed the block: `model_binding_mismatch` — it was
              created by a model whose reasoning the requested model may not read;
              `prefix_binding_mismatch` — the conversation before it differs from the
              conversation it was created in (the rest of that turn's consecutive thinking
              blocks are removed with it, each with this reason);
              `organization_binding_mismatch` — it was created under a different
              organization (an Anthropic organization, AWS account or Google Cloud project)
              and this organization is not one of its additional organizations;
              `end_user_binding_mismatch` — it was created for a different end user, or
              was removed by the consumer-organization binding. A block that would fail
              several checks reports one reason, in this order of precedence:
              `organization_binding_mismatch`, `end_user_binding_mismatch`,
              `model_binding_mismatch`, `prefix_binding_mismatch`.

              - `"model_binding_mismatch"`

              - `"prefix_binding_mismatch"`

              - `"organization_binding_mismatch"`

              - `"end_user_binding_mismatch"`

          - `BetaThinkingMismatchAllowedInputTransformation object`

            - `type: "thinking_mismatch_allowed"`

              Always `thinking_mismatch_allowed` for this entry type.

              default: thinking_mismatch_allowed

            - `path: string`

              Where the block is in your request, as `messages.{i}.content.{j}`:
              `i` indexes the `messages` array you sent and `j` that message's `content`
              array — the same form error messages use.

            - `reason: "model_binding_mismatch" or "prefix_binding_mismatch" or "organization_binding_mismatch" or "end_user_binding_mismatch"`

              Which binding check the block failed; the block was shown to the model all
              the same. Always `prefix_binding_mismatch` today — the conversation before
              the block differs from the conversation it was created in, or the block
              carries no record of one on a model that requires it. Were the check
              enforced for this request, the block would have been removed or the request
              rejected (`thinking.block_binding.prefix_mismatch_behavior`). A removal also
              takes the rest of that turn's consecutive thinking blocks, whereas here each
              block is checked on its own, so `thinking_mismatch_allowed` entries are a
              lower bound on what enforcement would remove.

              - `"model_binding_mismatch"`

              - `"prefix_binding_mismatch"`

              - `"organization_binding_mismatch"`

              - `"end_user_binding_mismatch"`

    - `BetaMessageBatchErroredResult object`

      - `type: "errored"`

        default: errored

      - `error: BetaErrorResponse`

        - `type: "error"`

          default: error

        - `error: BetaErrorObject`

          - `BetaInvalidRequestErrorObject object`

            - `type: "invalid_request_error"`

              The broad category of the error.

              default: invalid_request_error

            - `message: string`

              A human-readable explanation of the error. Its wording can change, so don't match on it.

              default: Invalid request

          - `BetaAuthenticationErrorObject object`

            - `type: "authentication_error"`

              The broad category of the error.

              default: authentication_error

            - `message: string`

              A human-readable explanation of the error. Its wording can change, so don't match on it.

              default: Authentication error

          - `BetaBillingErrorObject object`

            - `type: "billing_error"`

              The broad category of the error.

              default: billing_error

            - `message: string`

              A human-readable explanation of the error. Its wording can change, so don't match on it.

              default: Billing error

          - `BetaPermissionErrorObject object`

            - `type: "permission_error"`

              The broad category of the error.

              default: permission_error

            - `message: string`

              A human-readable explanation of the error. Its wording can change, so don't match on it.

              default: Permission denied

          - `BetaNotFoundErrorObject object`

            - `type: "not_found_error"`

              The broad category of the error.

              default: not_found_error

            - `message: string`

              A human-readable explanation of the error. Its wording can change, so don't match on it.

              default: Not found

          - `BetaRateLimitErrorObject object`

            - `type: "rate_limit_error"`

              The broad category of the error.

              default: rate_limit_error

            - `message: string`

              A human-readable explanation of the error. Its wording can change, so don't match on it.

              default: Rate limited

          - `BetaGatewayTimeoutErrorObject object`

            - `type: "timeout_error"`

              The broad category of the error.

              default: timeout_error

            - `message: string`

              A human-readable explanation of the error. Its wording can change, so don't match on it.

              default: Request timeout

          - `BetaAPIErrorObject object`

            - `type: "api_error"`

              The broad category of the error.

              default: api_error

            - `message: string`

              A human-readable explanation of the error. Its wording can change, so don't match on it.

              default: Internal server error

          - `BetaOverloadedErrorObject object`

            - `type: "overloaded_error"`

              The broad category of the error.

              default: overloaded_error

            - `message: string`

              A human-readable explanation of the error. Its wording can change, so don't match on it.

              default: Overloaded

        - `request_id: string or null`

    - `BetaMessageBatchCanceledResult object`

      - `type: "canceled"`

        default: canceled

    - `BetaMessageBatchExpiredResult object`

      - `type: "expired"`

        default: expired

#### Errors

Any method can also return the general [HTTP errors](https://platform.claude.com/docs/en/api/errors?sdk=http).

Each code below is the value of `error.details.error_code` in the response body.

- `claude_code_key_creator_not_member` (HTTP status 400)

  The API key belongs to the Claude Code workspace, and the user who created it is no longer a member of the organization or of that workspace.

- `cmek_key_disabled` (HTTP status 400)

  The workspace's customer-managed encryption key is disabled or revoked. Re-enable the key, then retry.

- `organization_on_hold` (HTTP status 400)

  Anthropic has disabled the organization for trust and safety reasons. An organization disabled for any other reason, such as billing, does not get this code. `appeal_url`, when present, is where the organization can appeal.

#### Example

```bash
curl https://api.anthropic.com/v1/messages/batches/$MESSAGE_BATCH_ID/results \
    -H 'anthropic-version: 2026-10-21' \
    -H "Authorization: Bearer $ANTHROPIC_API_KEY"
```

#### Example (Claude Platform on AWS)

```bash
curl https://aws-external-anthropic.$AWS_REGION.api.aws/v1/messages/batches/$MESSAGE_BATCH_ID/results \
    -H 'anthropic-version: 2026-10-21' \
    --aws-sigv4 "aws:amz:$AWS_REGION:aws-external-anthropic" \
    --user "$AWS_ACCESS_KEY_ID:$AWS_SECRET_ACCESS_KEY" \
    -H "x-amz-security-token: $AWS_SESSION_TOKEN" \
    -H "anthropic-workspace-id: $ANTHROPIC_AWS_WORKSPACE_ID"
```

#### Example (Google Cloud, Anthropic managed)

```bash
curl https://claude.googleapis.com/v1/projects/$ANTHROPIC_GOOGLE_CLOUD_PROJECT/locations/global/workspaces/$ANTHROPIC_GOOGLE_CLOUD_WORKSPACE_ID/invoke/v1/messages/batches/$MESSAGE_BATCH_ID/results \
    -H 'anthropic-version: 2026-10-21' \
    -H "Authorization: Bearer $(gcloud auth application-default print-access-token)"
```