---
title: Models
url: https://platform.claude.com/docs/en/api/beta/models
---

# Models

## List Models

**GET** `/v1/models`

List available models.

The Models API response can be used to determine which models are available for use in the API. More recently released models are listed first.

### Query parameters

- `after_id: optional string`

  ID of the object to use as a cursor for pagination. When provided, returns the page of results immediately after this object.

- `before_id: optional string`

  ID of the object to use as a cursor for pagination. When provided, returns the page of results immediately before this object.

- `"lifecycle[]": optional array of "active" or "deprecated" or "retired"`

  Filter the list to models in any of the given lifecycle stages (`active`, `deprecated`, or `retired`). Up to 3 values. When omitted, the list contains the `active` and `deprecated` models; `retired` models appear only when `retired` is requested explicitly.

  maxItems: 3

  - `"active"`

  - `"deprecated"`

  - `"retired"`

- `limit: optional number`

  Number of items to return per page.

  Defaults to `20`. Ranges from `1` to `1000`.

  default: 20, minimum: 1, maximum: 1000

### Headers

- `"anthropic-version": optional string`

  The version of the Claude API you want to use.

  Read more about versioning and our version history [here](https://platform.claude.com/docs/en/api/versioning?sdk=http).

- `"anthropic-beta": optional array of AnthropicBeta`

  Optional header to specify the beta version(s) you want to use.

  - `string`

  - `"computer-use-2024-10-22"`

  - `"computer-use-2025-01-24"`

  - `"output-128k-2025-02-19"`

  - `"mcp-client-2025-04-04"`

  - `"mcp-client-2025-11-20"`

  - `"dev-full-thinking-2025-05-14"`

  - `"interleaved-thinking-2025-05-14"`

  - `"code-execution-2025-05-22"`

  - `"context-1m-2025-08-07"`

  - `"context-management-2025-06-27"`

  - `"model-context-window-exceeded-2025-08-26"`

  - `"fast-mode-2026-02-01"`

  - `"output-300k-2026-03-24"`

  - `"user-profiles-2026-03-24"`

  - `"user-profiles-2026-08-18"`

  - `"user-profiles-2026-09-04"`

  - `"advisor-tool-2026-03-01"`

  - `"managed-agents-2026-04-01"`

  - `"dreaming-2026-04-21"`

  - `"thinking-token-count-2026-05-13"`

  - `"server-side-fallback-2026-06-01"`

  - `"server-side-fallback-2026-07-01"`

  - `"fallback-credit-2026-06-01"`

  - `"fallback-credit-2026-07-01"`

  - `"agent-memory-2026-07-22"`

  - `"mid-conversation-tool-changes-2026-07-01"`

  - `"compact-2026-01-12"`

  - `"computer-use-2025-11-24"`

  - `"mcp-tunnels-2026-06-22"`

  - `"structured-outputs-2025-11-13"`

  - `"task-budgets-2026-03-13"`

  - `"thinking-display-updates-2026-08-18"`

  - `"mid-conversation-output-config-2026-07-01"`

  - `"thinking-binding-controls-2026-08-01"`

  - `"mid-conversation-system-clear-at-2026-08-21"`

  - `"compact-2026-09-04"`

  - `"inline-tools-2026-09-15"`

  - `"mcp-client-2026-09-15"`

  - `"ce-plugins-2026-09-01"`

  - `"spend-limit-reads-2026-09-26"`

  - `"telemetry-destinations-2026-08-11"`

  - `"webhooks-2026-10-07"`

  - `"admin-user-sign-out-2026-10-08"`

  - `"message-threads-2026-08-12"`

  - `"analytics-usage-cost-2026-08-24"`

  - `"experimental-claude-tag-2026-10-21"`

  - `"admin-ip-allowlist-2026-10-22"`

  - `"ce-claude-code-managed-settings-2026-10-06"`

  - `"ce-connectors-2026-09-16"`

  - `"ce-project-tags-2026-10-09"`

  - `"efs-2026-10-01"`

  - `"google-managed-data-controls-2026-09-01"`

  - `"mcp-client-2026-11-21"`

  - `"platform-efs-attestation-2026-11-05"`

  - `"resumption-2026-10-08"`

  - `"thinking-display-titles-2026-12-01"`

  - `"user-profiles-billing-2026-10-01"`

- `"anthropic-workspace-id": optional string`

  Optional header to select the Workspace for this request. The value is a Workspace ID (for example, `wrkspc_011CZkZaBF1tNoB5wlCeusgy`).

  Only needed for credentials that can act on more than one Workspace. A credential that belongs to a specific Workspace may omit it; if sent, it must match that Workspace.

### Returns

- `data: array of BetaModelInfo`

  - `type: "model"`

    Object type.

    For Models, this is always `"model"`.

    default: model

  - `id: string`

    Unique model identifier.

  - `allowed_fallback_models: array of string or null`

    Model IDs this model accepts as `fallbacks[i].model` on the Messages API. An empty list means the `fallbacks` parameter is not supported for this model as primary.

  - `capabilities: BetaModelCapabilities or null`

    Object mapping capability names to their support details. Keys are always present for all known capabilities.

    - `async_tools: BetaCapabilitySupport`

      Whether the model accepts async tools: the `wait_20261101` tool, a `tool_result` whose `status` is `running`, and later results for the same tool call. When `supported` is false, a request that uses any of them gets a 400 from this model.

      - `supported: boolean`

        Whether this capability is supported by the model.

    - `batch: BetaCapabilitySupport`

      Whether the model supports the Batch API.

    - `citations: BetaCapabilitySupport`

      Whether the model supports citation generation.

    - `code_execution: BetaCapabilitySupport`

      Whether code that the model runs in the code execution tool can call the request's other tools, as in programmatic tool calling and dynamic filtering for web search and web fetch. Support for the code execution tool itself is in `server_tools.code_execution`.

    - `compaction: BetaCompactionCapability or null`

      Server-side compaction support (the top-level `compaction` parameter) and the accepted `compaction.type` values.

      - `summarize: BetaCapabilitySupport`

        Whether the summarize compaction type is supported.

      - `supported: boolean`

        Whether this capability is supported by the model.

    - `context_management: BetaContextManagementCapability`

      Context management support and available strategies.

      - `clear_thinking_20251015: BetaCapabilitySupport or null`

        Whether the clear_thinking_20251015 strategy is supported.

      - `clear_tool_uses_20250919: BetaCapabilitySupport or null`

        Whether the clear_tool_uses_20250919 strategy is supported.

      - `compact_20260112: BetaCapabilitySupport or null`

        Whether the compact_20260112 strategy is supported.

      - `supported: boolean`

        Whether this capability is supported by the model.

    - `effort: BetaEffortCapability`

      Effort (reasoning_effort) support and available levels.

      - `high: BetaCapabilitySupport`

        Whether the model supports high effort level.

      - `low: BetaCapabilitySupport`

        Whether the model supports low effort level.

      - `max: BetaCapabilitySupport`

        Whether the model supports max effort level.

      - `medium: BetaCapabilitySupport`

        Whether the model supports medium effort level.

      - `supported: boolean`

        Whether this capability is supported by the model.

      - `xhigh: BetaCapabilitySupport or null`

        Whether the model supports xhigh effort level.

    - `image_input: BetaCapabilitySupport`

      Whether the model accepts image content blocks.

    - `pdf_input: BetaCapabilitySupport`

      Whether the model accepts PDF content blocks.

    - `server_tools: BetaServerToolsCapability`

      Whether this model supports the web search and code execution server tools. `supported` is true when the model supports at least one of the tools. A supported tool can still be rejected for your organization, for example when an admin has turned web search off.

      - `code_execution: BetaCapabilitySupport`

        Whether the model supports the code execution tool: true when the model supports at least one version of the tool, not necessarily every version.

      - `supported: boolean`

        Whether this capability is supported by the model.

      - `web_search: BetaCapabilitySupport`

        Whether the model supports the web search tool: true when the model supports at least one version of the tool, not necessarily every version.

    - `structured_outputs: BetaCapabilitySupport`

      Whether the model supports structured output / JSON mode / strict tool schemas.

    - `thinking: BetaThinkingCapability`

      Thinking capability and supported type configurations.

      - `supported: boolean`

        Whether this capability is supported by the model.

      - `types: BetaThinkingTypes`

        Supported thinking type configurations.

        - `adaptive: BetaCapabilitySupport`

          Whether the model accepts thinking with type 'adaptive' (the model decides whether and how much to think).

        - `between_tools: BetaCapabilitySupport`

          Whether the model accepts thinking with type 'between_tools' (thinking turned off, and any short progress updates the model writes between tool calls come back as thinking blocks). False exactly when a request that sends it gets a 400 from this model. A request that sends 'between_tools' can still be rejected for another reason, such as an effort level the model does not allow with thinking off.

        - `disabled: BetaCapabilitySupport`

          Whether the model accepts thinking with type 'disabled' (thinking turned off). False exactly when a request that sends it gets a 400 from this model. True on a model that does not support thinking. A request that sends 'disabled' can still be rejected for another reason, such as an effort level the model does not allow with thinking off.

        - `enabled: BetaCapabilitySupport`

          Whether the model accepts thinking with type 'enabled' (extended thinking with a caller-set `budget_tokens`).

  - `created_at: string`

    RFC 3339 datetime string representing the time at which the model was released. May be set to an epoch value if the release date is unknown.

    format: date-time

  - `deprecated_at: string or null`

    RFC 3339 datetime string representing the time of the model's most recent deprecation. Populated for `deprecated` and `retired` models; `null` while the model is `active`.

    format: date-time

  - `display_name: string`

    A human-readable name for the model.

  - `lifecycle: "active" or "deprecated" or "retired"`

    The model's current lifecycle stage.

    - `active`: The model is available for use, open to new adopters, and not scheduled for retirement.
    - `deprecated`: The model remains callable for organizations with existing access, but is headed for retirement and closed to new adopters.
    - `retired`: The model is no longer available for use; inference requests naming it fail. It remains in the catalogue as the historical record of its retirement.

    default: active

    - `"active"`

    - `"deprecated"`

    - `"retired"`

  - `line: BetaModelLine or null`

    The model line this model belongs to, such as `opus` for both Claude Opus 4.5 and Claude Opus 4.6. More lines may be added. `null` when the model belongs to no line; do not infer a line from the `id`.

    - `"haiku"`

    - `"sonnet"`

    - `"opus"`

    - `"fable"`

    - `"mythos"`

  - `max_input_tokens: number or null`

    Maximum input context window size in tokens for this model.

  - `max_tokens: number or null`

    Maximum value for the `max_tokens` parameter when using this model.

  - `retires_at: string or null`

    RFC 3339 datetime string representing the model's currently scheduled retirement date. The schedule can be revised until retirement occurs; `null` while the model is `active` or while no retirement is scheduled. A past date on a `deprecated` model means retirement is overdue, not that it has occurred: `lifecycle` is the retirement signal.

    format: date-time

- `first_id: string or null`

  First ID in the `data` list. Can be used as the `before_id` for the previous page.

- `has_more: boolean`

  Indicates if there are more results in the requested page direction.

- `last_id: string or null`

  Last ID in the `data` list. Can be used as the `after_id` for the next page.

### Errors

Any method can also return the general [HTTP errors](https://platform.claude.com/docs/en/api/errors?sdk=http).

Each code below is the value of `error.details.error_code` in the response body.

- `claude_code_key_creator_not_member` (HTTP status 400)

  The API key belongs to the Claude Code workspace, and the user who created it is no longer a member of the organization or of that workspace.

- `organization_on_hold` (HTTP status 400)

  Anthropic has disabled the organization for trust and safety reasons. An organization disabled for any other reason, such as billing, does not get this code. `appeal_url`, when present, is where the organization can appeal.

### Example

```bash
curl https://api.anthropic.com/v1/models \
    -H 'anthropic-version: 2026-10-21' \
    -H "Authorization: Bearer $ANTHROPIC_API_KEY"
```

#### Response (200)

```json
{
  "data": [
    {
      "id": "claude-opus-5-5",
      "allowed_fallback_models": [
        "string"
      ],
      "capabilities": {
        "async_tools": {
          "supported": true
        },
        "batch": {
          "supported": true
        },
        "citations": {
          "supported": true
        },
        "code_execution": {
          "supported": true
        },
        "compaction": {
          "summarize": {
            "supported": true
          },
          "supported": true
        },
        "context_management": {
          "clear_thinking_20251015": {
            "supported": true
          },
          "clear_tool_uses_20250919": {
            "supported": true
          },
          "compact_20260112": {
            "supported": true
          },
          "supported": true
        },
        "effort": {
          "high": {
            "supported": true
          },
          "low": {
            "supported": true
          },
          "max": {
            "supported": true
          },
          "medium": {
            "supported": true
          },
          "supported": true,
          "xhigh": {
            "supported": true
          }
        },
        "image_input": {
          "supported": true
        },
        "pdf_input": {
          "supported": true
        },
        "server_tools": {
          "code_execution": {
            "supported": true
          },
          "supported": true,
          "web_search": {
            "supported": true
          }
        },
        "structured_outputs": {
          "supported": true
        },
        "thinking": {
          "supported": true,
          "types": {
            "adaptive": {
              "supported": true
            },
            "between_tools": {
              "supported": true
            },
            "disabled": {
              "supported": true
            },
            "enabled": {
              "supported": true
            }
          }
        }
      },
      "created_at": "2026-09-21T00:00:00Z",
      "deprecated_at": "2019-12-27T18:11:19.117Z",
      "display_name": "Claude Opus 5.5",
      "lifecycle": "active",
      "line": "opus",
      "max_input_tokens": 0,
      "max_tokens": 0,
      "retires_at": "2019-12-27T18:11:19.117Z",
      "type": "model"
    }
  ],
  "first_id": "first_id",
  "has_more": true,
  "last_id": "last_id"
}
```

### Example (Claude Platform on AWS)

```bash
curl https://aws-external-anthropic.$AWS_REGION.api.aws/v1/models \
    -H 'anthropic-version: 2026-10-21' \
    --aws-sigv4 "aws:amz:$AWS_REGION:aws-external-anthropic" \
    --user "$AWS_ACCESS_KEY_ID:$AWS_SECRET_ACCESS_KEY" \
    -H "x-amz-security-token: $AWS_SESSION_TOKEN" \
    -H "anthropic-workspace-id: $ANTHROPIC_AWS_WORKSPACE_ID"
```

### Example (Google Cloud, Anthropic managed)

```bash
curl https://claude.googleapis.com/v1/projects/$ANTHROPIC_GOOGLE_CLOUD_PROJECT/locations/global/workspaces/$ANTHROPIC_GOOGLE_CLOUD_WORKSPACE_ID/invoke/v1/models \
    -H 'anthropic-version: 2026-10-21' \
    -H "Authorization: Bearer $(gcloud auth application-default print-access-token)"
```

## Get a Model

**GET** `/v1/models/{model_id}`

Get a specific model.

The Models API response can be used to determine information about a specific model or resolve a model alias to a model ID.

### Path parameters

- `model_id: string`

  Model identifier or alias.

### Headers

- `"anthropic-version": optional string`

  The version of the Claude API you want to use.

  Read more about versioning and our version history [here](https://platform.claude.com/docs/en/api/versioning?sdk=http).

- `"anthropic-beta": optional array of AnthropicBeta`

  Optional header to specify the beta version(s) you want to use.

  - `string`

  - `"computer-use-2024-10-22"`

  - `"computer-use-2025-01-24"`

  - `"output-128k-2025-02-19"`

  - `"mcp-client-2025-04-04"`

  - `"mcp-client-2025-11-20"`

  - `"dev-full-thinking-2025-05-14"`

  - `"interleaved-thinking-2025-05-14"`

  - `"code-execution-2025-05-22"`

  - `"context-1m-2025-08-07"`

  - `"context-management-2025-06-27"`

  - `"model-context-window-exceeded-2025-08-26"`

  - `"fast-mode-2026-02-01"`

  - `"output-300k-2026-03-24"`

  - `"user-profiles-2026-03-24"`

  - `"user-profiles-2026-08-18"`

  - `"user-profiles-2026-09-04"`

  - `"advisor-tool-2026-03-01"`

  - `"managed-agents-2026-04-01"`

  - `"dreaming-2026-04-21"`

  - `"thinking-token-count-2026-05-13"`

  - `"server-side-fallback-2026-06-01"`

  - `"server-side-fallback-2026-07-01"`

  - `"fallback-credit-2026-06-01"`

  - `"fallback-credit-2026-07-01"`

  - `"agent-memory-2026-07-22"`

  - `"mid-conversation-tool-changes-2026-07-01"`

  - `"compact-2026-01-12"`

  - `"computer-use-2025-11-24"`

  - `"mcp-tunnels-2026-06-22"`

  - `"structured-outputs-2025-11-13"`

  - `"task-budgets-2026-03-13"`

  - `"thinking-display-updates-2026-08-18"`

  - `"mid-conversation-output-config-2026-07-01"`

  - `"thinking-binding-controls-2026-08-01"`

  - `"mid-conversation-system-clear-at-2026-08-21"`

  - `"compact-2026-09-04"`

  - `"inline-tools-2026-09-15"`

  - `"mcp-client-2026-09-15"`

  - `"ce-plugins-2026-09-01"`

  - `"spend-limit-reads-2026-09-26"`

  - `"telemetry-destinations-2026-08-11"`

  - `"webhooks-2026-10-07"`

  - `"admin-user-sign-out-2026-10-08"`

  - `"message-threads-2026-08-12"`

  - `"analytics-usage-cost-2026-08-24"`

  - `"experimental-claude-tag-2026-10-21"`

  - `"admin-ip-allowlist-2026-10-22"`

  - `"ce-claude-code-managed-settings-2026-10-06"`

  - `"ce-connectors-2026-09-16"`

  - `"ce-project-tags-2026-10-09"`

  - `"efs-2026-10-01"`

  - `"google-managed-data-controls-2026-09-01"`

  - `"mcp-client-2026-11-21"`

  - `"platform-efs-attestation-2026-11-05"`

  - `"resumption-2026-10-08"`

  - `"thinking-display-titles-2026-12-01"`

  - `"user-profiles-billing-2026-10-01"`

- `"anthropic-workspace-id": optional string`

  Optional header to select the Workspace for this request. The value is a Workspace ID (for example, `wrkspc_011CZkZaBF1tNoB5wlCeusgy`).

  Only needed for credentials that can act on more than one Workspace. A credential that belongs to a specific Workspace may omit it; if sent, it must match that Workspace.

### Returns

- `BetaModelInfo object`

  - `type: "model"`

    Object type.

    For Models, this is always `"model"`.

    default: model

  - `id: string`

    Unique model identifier.

  - `allowed_fallback_models: array of string or null`

    Model IDs this model accepts as `fallbacks[i].model` on the Messages API. An empty list means the `fallbacks` parameter is not supported for this model as primary.

  - `capabilities: BetaModelCapabilities or null`

    Object mapping capability names to their support details. Keys are always present for all known capabilities.

    - `async_tools: BetaCapabilitySupport`

      Whether the model accepts async tools: the `wait_20261101` tool, a `tool_result` whose `status` is `running`, and later results for the same tool call. When `supported` is false, a request that uses any of them gets a 400 from this model.

      - `supported: boolean`

        Whether this capability is supported by the model.

    - `batch: BetaCapabilitySupport`

      Whether the model supports the Batch API.

    - `citations: BetaCapabilitySupport`

      Whether the model supports citation generation.

    - `code_execution: BetaCapabilitySupport`

      Whether code that the model runs in the code execution tool can call the request's other tools, as in programmatic tool calling and dynamic filtering for web search and web fetch. Support for the code execution tool itself is in `server_tools.code_execution`.

    - `compaction: BetaCompactionCapability or null`

      Server-side compaction support (the top-level `compaction` parameter) and the accepted `compaction.type` values.

      - `summarize: BetaCapabilitySupport`

        Whether the summarize compaction type is supported.

      - `supported: boolean`

        Whether this capability is supported by the model.

    - `context_management: BetaContextManagementCapability`

      Context management support and available strategies.

      - `clear_thinking_20251015: BetaCapabilitySupport or null`

        Whether the clear_thinking_20251015 strategy is supported.

      - `clear_tool_uses_20250919: BetaCapabilitySupport or null`

        Whether the clear_tool_uses_20250919 strategy is supported.

      - `compact_20260112: BetaCapabilitySupport or null`

        Whether the compact_20260112 strategy is supported.

      - `supported: boolean`

        Whether this capability is supported by the model.

    - `effort: BetaEffortCapability`

      Effort (reasoning_effort) support and available levels.

      - `high: BetaCapabilitySupport`

        Whether the model supports high effort level.

      - `low: BetaCapabilitySupport`

        Whether the model supports low effort level.

      - `max: BetaCapabilitySupport`

        Whether the model supports max effort level.

      - `medium: BetaCapabilitySupport`

        Whether the model supports medium effort level.

      - `supported: boolean`

        Whether this capability is supported by the model.

      - `xhigh: BetaCapabilitySupport or null`

        Whether the model supports xhigh effort level.

    - `image_input: BetaCapabilitySupport`

      Whether the model accepts image content blocks.

    - `pdf_input: BetaCapabilitySupport`

      Whether the model accepts PDF content blocks.

    - `server_tools: BetaServerToolsCapability`

      Whether this model supports the web search and code execution server tools. `supported` is true when the model supports at least one of the tools. A supported tool can still be rejected for your organization, for example when an admin has turned web search off.

      - `code_execution: BetaCapabilitySupport`

        Whether the model supports the code execution tool: true when the model supports at least one version of the tool, not necessarily every version.

      - `supported: boolean`

        Whether this capability is supported by the model.

      - `web_search: BetaCapabilitySupport`

        Whether the model supports the web search tool: true when the model supports at least one version of the tool, not necessarily every version.

    - `structured_outputs: BetaCapabilitySupport`

      Whether the model supports structured output / JSON mode / strict tool schemas.

    - `thinking: BetaThinkingCapability`

      Thinking capability and supported type configurations.

      - `supported: boolean`

        Whether this capability is supported by the model.

      - `types: BetaThinkingTypes`

        Supported thinking type configurations.

        - `adaptive: BetaCapabilitySupport`

          Whether the model accepts thinking with type 'adaptive' (the model decides whether and how much to think).

        - `between_tools: BetaCapabilitySupport`

          Whether the model accepts thinking with type 'between_tools' (thinking turned off, and any short progress updates the model writes between tool calls come back as thinking blocks). False exactly when a request that sends it gets a 400 from this model. A request that sends 'between_tools' can still be rejected for another reason, such as an effort level the model does not allow with thinking off.

        - `disabled: BetaCapabilitySupport`

          Whether the model accepts thinking with type 'disabled' (thinking turned off). False exactly when a request that sends it gets a 400 from this model. True on a model that does not support thinking. A request that sends 'disabled' can still be rejected for another reason, such as an effort level the model does not allow with thinking off.

        - `enabled: BetaCapabilitySupport`

          Whether the model accepts thinking with type 'enabled' (extended thinking with a caller-set `budget_tokens`).

  - `created_at: string`

    RFC 3339 datetime string representing the time at which the model was released. May be set to an epoch value if the release date is unknown.

    format: date-time

  - `deprecated_at: string or null`

    RFC 3339 datetime string representing the time of the model's most recent deprecation. Populated for `deprecated` and `retired` models; `null` while the model is `active`.

    format: date-time

  - `display_name: string`

    A human-readable name for the model.

  - `lifecycle: "active" or "deprecated" or "retired"`

    The model's current lifecycle stage.

    - `active`: The model is available for use, open to new adopters, and not scheduled for retirement.
    - `deprecated`: The model remains callable for organizations with existing access, but is headed for retirement and closed to new adopters.
    - `retired`: The model is no longer available for use; inference requests naming it fail. It remains in the catalogue as the historical record of its retirement.

    default: active

    - `"active"`

    - `"deprecated"`

    - `"retired"`

  - `line: BetaModelLine or null`

    The model line this model belongs to, such as `opus` for both Claude Opus 4.5 and Claude Opus 4.6. More lines may be added. `null` when the model belongs to no line; do not infer a line from the `id`.

    - `"haiku"`

    - `"sonnet"`

    - `"opus"`

    - `"fable"`

    - `"mythos"`

  - `max_input_tokens: number or null`

    Maximum input context window size in tokens for this model.

  - `max_tokens: number or null`

    Maximum value for the `max_tokens` parameter when using this model.

  - `retires_at: string or null`

    RFC 3339 datetime string representing the model's currently scheduled retirement date. The schedule can be revised until retirement occurs; `null` while the model is `active` or while no retirement is scheduled. A past date on a `deprecated` model means retirement is overdue, not that it has occurred: `lifecycle` is the retirement signal.

    format: date-time

### Errors

Any method can also return the general [HTTP errors](https://platform.claude.com/docs/en/api/errors?sdk=http).

Each code below is the value of `error.details.error_code` in the response body.

- `claude_code_key_creator_not_member` (HTTP status 400)

  The API key belongs to the Claude Code workspace, and the user who created it is no longer a member of the organization or of that workspace.

- `organization_on_hold` (HTTP status 400)

  Anthropic has disabled the organization for trust and safety reasons. An organization disabled for any other reason, such as billing, does not get this code. `appeal_url`, when present, is where the organization can appeal.

### Example

```bash
curl https://api.anthropic.com/v1/models/$MODEL_ID \
    -H 'anthropic-version: 2026-10-21' \
    -H "Authorization: Bearer $ANTHROPIC_API_KEY"
```

#### Response (200)

```json
{
  "id": "claude-opus-5-5",
  "allowed_fallback_models": [
    "string"
  ],
  "capabilities": {
    "async_tools": {
      "supported": true
    },
    "batch": {
      "supported": true
    },
    "citations": {
      "supported": true
    },
    "code_execution": {
      "supported": true
    },
    "compaction": {
      "summarize": {
        "supported": true
      },
      "supported": true
    },
    "context_management": {
      "clear_thinking_20251015": {
        "supported": true
      },
      "clear_tool_uses_20250919": {
        "supported": true
      },
      "compact_20260112": {
        "supported": true
      },
      "supported": true
    },
    "effort": {
      "high": {
        "supported": true
      },
      "low": {
        "supported": true
      },
      "max": {
        "supported": true
      },
      "medium": {
        "supported": true
      },
      "supported": true,
      "xhigh": {
        "supported": true
      }
    },
    "image_input": {
      "supported": true
    },
    "pdf_input": {
      "supported": true
    },
    "server_tools": {
      "code_execution": {
        "supported": true
      },
      "supported": true,
      "web_search": {
        "supported": true
      }
    },
    "structured_outputs": {
      "supported": true
    },
    "thinking": {
      "supported": true,
      "types": {
        "adaptive": {
          "supported": true
        },
        "between_tools": {
          "supported": true
        },
        "disabled": {
          "supported": true
        },
        "enabled": {
          "supported": true
        }
      }
    }
  },
  "created_at": "2026-09-21T00:00:00Z",
  "deprecated_at": "2019-12-27T18:11:19.117Z",
  "display_name": "Claude Opus 5.5",
  "lifecycle": "active",
  "line": "opus",
  "max_input_tokens": 0,
  "max_tokens": 0,
  "retires_at": "2019-12-27T18:11:19.117Z",
  "type": "model"
}
```

### Example (Claude Platform on AWS)

```bash
curl https://aws-external-anthropic.$AWS_REGION.api.aws/v1/models/$MODEL_ID \
    -H 'anthropic-version: 2026-10-21' \
    --aws-sigv4 "aws:amz:$AWS_REGION:aws-external-anthropic" \
    --user "$AWS_ACCESS_KEY_ID:$AWS_SECRET_ACCESS_KEY" \
    -H "x-amz-security-token: $AWS_SESSION_TOKEN" \
    -H "anthropic-workspace-id: $ANTHROPIC_AWS_WORKSPACE_ID"
```

### Example (Google Cloud, Anthropic managed)

```bash
curl https://claude.googleapis.com/v1/projects/$ANTHROPIC_GOOGLE_CLOUD_PROJECT/locations/global/workspaces/$ANTHROPIC_GOOGLE_CLOUD_WORKSPACE_ID/invoke/v1/models/$MODEL_ID \
    -H 'anthropic-version: 2026-10-21' \
    -H "Authorization: Bearer $(gcloud auth application-default print-access-token)"
```

## Domain types

### Beta Capability Support

- `BetaCapabilitySupport object`

  Indicates whether a capability is supported.

  - `supported: boolean`

    Whether this capability is supported by the model.

### Beta Compaction Capability

- `BetaCompactionCapability object`

  Compaction capability details: whether the model accepts the top-level
  `compaction` request parameter, with one entry per supported
  `compaction.type` value.

  - `summarize: BetaCapabilitySupport`

    Whether the summarize compaction type is supported.

    - `supported: boolean`

      Whether this capability is supported by the model.

  - `supported: boolean`

    Whether this capability is supported by the model.

### Beta Context Management Capability

- `BetaContextManagementCapability object`

  Context management capability details.

  - `clear_thinking_20251015: BetaCapabilitySupport or null`

    Whether the clear_thinking_20251015 strategy is supported.

    - `supported: boolean`

      Whether this capability is supported by the model.

  - `clear_tool_uses_20250919: BetaCapabilitySupport or null`

    Whether the clear_tool_uses_20250919 strategy is supported.

  - `compact_20260112: BetaCapabilitySupport or null`

    Whether the compact_20260112 strategy is supported.

  - `supported: boolean`

    Whether this capability is supported by the model.

### Beta Effort Capability

- `BetaEffortCapability object`

  Effort (reasoning_effort) capability details.

  - `high: BetaCapabilitySupport`

    Whether the model supports high effort level.

    - `supported: boolean`

      Whether this capability is supported by the model.

  - `low: BetaCapabilitySupport`

    Whether the model supports low effort level.

  - `max: BetaCapabilitySupport`

    Whether the model supports max effort level.

  - `medium: BetaCapabilitySupport`

    Whether the model supports medium effort level.

  - `supported: boolean`

    Whether this capability is supported by the model.

  - `xhigh: BetaCapabilitySupport or null`

    Whether the model supports xhigh effort level.

### Beta Model Capabilities

- `BetaModelCapabilities object`

  Model capability information.

  - `async_tools: BetaCapabilitySupport`

    Whether the model accepts async tools: the `wait_20261101` tool, a `tool_result` whose `status` is `running`, and later results for the same tool call. When `supported` is false, a request that uses any of them gets a 400 from this model.

    - `supported: boolean`

      Whether this capability is supported by the model.

  - `batch: BetaCapabilitySupport`

    Whether the model supports the Batch API.

  - `citations: BetaCapabilitySupport`

    Whether the model supports citation generation.

  - `code_execution: BetaCapabilitySupport`

    Whether code that the model runs in the code execution tool can call the request's other tools, as in programmatic tool calling and dynamic filtering for web search and web fetch. Support for the code execution tool itself is in `server_tools.code_execution`.

  - `compaction: BetaCompactionCapability or null`

    Server-side compaction support (the top-level `compaction` parameter) and the accepted `compaction.type` values.

    - `summarize: BetaCapabilitySupport`

      Whether the summarize compaction type is supported.

    - `supported: boolean`

      Whether this capability is supported by the model.

  - `context_management: BetaContextManagementCapability`

    Context management support and available strategies.

    - `clear_thinking_20251015: BetaCapabilitySupport or null`

      Whether the clear_thinking_20251015 strategy is supported.

    - `clear_tool_uses_20250919: BetaCapabilitySupport or null`

      Whether the clear_tool_uses_20250919 strategy is supported.

    - `compact_20260112: BetaCapabilitySupport or null`

      Whether the compact_20260112 strategy is supported.

    - `supported: boolean`

      Whether this capability is supported by the model.

  - `effort: BetaEffortCapability`

    Effort (reasoning_effort) support and available levels.

    - `high: BetaCapabilitySupport`

      Whether the model supports high effort level.

    - `low: BetaCapabilitySupport`

      Whether the model supports low effort level.

    - `max: BetaCapabilitySupport`

      Whether the model supports max effort level.

    - `medium: BetaCapabilitySupport`

      Whether the model supports medium effort level.

    - `supported: boolean`

      Whether this capability is supported by the model.

    - `xhigh: BetaCapabilitySupport or null`

      Whether the model supports xhigh effort level.

  - `image_input: BetaCapabilitySupport`

    Whether the model accepts image content blocks.

  - `pdf_input: BetaCapabilitySupport`

    Whether the model accepts PDF content blocks.

  - `server_tools: BetaServerToolsCapability`

    Whether this model supports the web search and code execution server tools. `supported` is true when the model supports at least one of the tools. A supported tool can still be rejected for your organization, for example when an admin has turned web search off.

    - `code_execution: BetaCapabilitySupport`

      Whether the model supports the code execution tool: true when the model supports at least one version of the tool, not necessarily every version.

    - `supported: boolean`

      Whether this capability is supported by the model.

    - `web_search: BetaCapabilitySupport`

      Whether the model supports the web search tool: true when the model supports at least one version of the tool, not necessarily every version.

  - `structured_outputs: BetaCapabilitySupport`

    Whether the model supports structured output / JSON mode / strict tool schemas.

  - `thinking: BetaThinkingCapability`

    Thinking capability and supported type configurations.

    - `supported: boolean`

      Whether this capability is supported by the model.

    - `types: BetaThinkingTypes`

      Supported thinking type configurations.

      - `adaptive: BetaCapabilitySupport`

        Whether the model accepts thinking with type 'adaptive' (the model decides whether and how much to think).

      - `between_tools: BetaCapabilitySupport`

        Whether the model accepts thinking with type 'between_tools' (thinking turned off, and any short progress updates the model writes between tool calls come back as thinking blocks). False exactly when a request that sends it gets a 400 from this model. A request that sends 'between_tools' can still be rejected for another reason, such as an effort level the model does not allow with thinking off.

      - `disabled: BetaCapabilitySupport`

        Whether the model accepts thinking with type 'disabled' (thinking turned off). False exactly when a request that sends it gets a 400 from this model. True on a model that does not support thinking. A request that sends 'disabled' can still be rejected for another reason, such as an effort level the model does not allow with thinking off.

      - `enabled: BetaCapabilitySupport`

        Whether the model accepts thinking with type 'enabled' (extended thinking with a caller-set `budget_tokens`).

### Beta Model Info

- `BetaModelInfo object`

  - `type: "model"`

    Object type.

    For Models, this is always `"model"`.

    default: model

  - `id: string`

    Unique model identifier.

  - `allowed_fallback_models: array of string or null`

    Model IDs this model accepts as `fallbacks[i].model` on the Messages API. An empty list means the `fallbacks` parameter is not supported for this model as primary.

  - `capabilities: BetaModelCapabilities or null`

    Object mapping capability names to their support details. Keys are always present for all known capabilities.

    - `async_tools: BetaCapabilitySupport`

      Whether the model accepts async tools: the `wait_20261101` tool, a `tool_result` whose `status` is `running`, and later results for the same tool call. When `supported` is false, a request that uses any of them gets a 400 from this model.

      - `supported: boolean`

        Whether this capability is supported by the model.

    - `batch: BetaCapabilitySupport`

      Whether the model supports the Batch API.

    - `citations: BetaCapabilitySupport`

      Whether the model supports citation generation.

    - `code_execution: BetaCapabilitySupport`

      Whether code that the model runs in the code execution tool can call the request's other tools, as in programmatic tool calling and dynamic filtering for web search and web fetch. Support for the code execution tool itself is in `server_tools.code_execution`.

    - `compaction: BetaCompactionCapability or null`

      Server-side compaction support (the top-level `compaction` parameter) and the accepted `compaction.type` values.

      - `summarize: BetaCapabilitySupport`

        Whether the summarize compaction type is supported.

      - `supported: boolean`

        Whether this capability is supported by the model.

    - `context_management: BetaContextManagementCapability`

      Context management support and available strategies.

      - `clear_thinking_20251015: BetaCapabilitySupport or null`

        Whether the clear_thinking_20251015 strategy is supported.

      - `clear_tool_uses_20250919: BetaCapabilitySupport or null`

        Whether the clear_tool_uses_20250919 strategy is supported.

      - `compact_20260112: BetaCapabilitySupport or null`

        Whether the compact_20260112 strategy is supported.

      - `supported: boolean`

        Whether this capability is supported by the model.

    - `effort: BetaEffortCapability`

      Effort (reasoning_effort) support and available levels.

      - `high: BetaCapabilitySupport`

        Whether the model supports high effort level.

      - `low: BetaCapabilitySupport`

        Whether the model supports low effort level.

      - `max: BetaCapabilitySupport`

        Whether the model supports max effort level.

      - `medium: BetaCapabilitySupport`

        Whether the model supports medium effort level.

      - `supported: boolean`

        Whether this capability is supported by the model.

      - `xhigh: BetaCapabilitySupport or null`

        Whether the model supports xhigh effort level.

    - `image_input: BetaCapabilitySupport`

      Whether the model accepts image content blocks.

    - `pdf_input: BetaCapabilitySupport`

      Whether the model accepts PDF content blocks.

    - `server_tools: BetaServerToolsCapability`

      Whether this model supports the web search and code execution server tools. `supported` is true when the model supports at least one of the tools. A supported tool can still be rejected for your organization, for example when an admin has turned web search off.

      - `code_execution: BetaCapabilitySupport`

        Whether the model supports the code execution tool: true when the model supports at least one version of the tool, not necessarily every version.

      - `supported: boolean`

        Whether this capability is supported by the model.

      - `web_search: BetaCapabilitySupport`

        Whether the model supports the web search tool: true when the model supports at least one version of the tool, not necessarily every version.

    - `structured_outputs: BetaCapabilitySupport`

      Whether the model supports structured output / JSON mode / strict tool schemas.

    - `thinking: BetaThinkingCapability`

      Thinking capability and supported type configurations.

      - `supported: boolean`

        Whether this capability is supported by the model.

      - `types: BetaThinkingTypes`

        Supported thinking type configurations.

        - `adaptive: BetaCapabilitySupport`

          Whether the model accepts thinking with type 'adaptive' (the model decides whether and how much to think).

        - `between_tools: BetaCapabilitySupport`

          Whether the model accepts thinking with type 'between_tools' (thinking turned off, and any short progress updates the model writes between tool calls come back as thinking blocks). False exactly when a request that sends it gets a 400 from this model. A request that sends 'between_tools' can still be rejected for another reason, such as an effort level the model does not allow with thinking off.

        - `disabled: BetaCapabilitySupport`

          Whether the model accepts thinking with type 'disabled' (thinking turned off). False exactly when a request that sends it gets a 400 from this model. True on a model that does not support thinking. A request that sends 'disabled' can still be rejected for another reason, such as an effort level the model does not allow with thinking off.

        - `enabled: BetaCapabilitySupport`

          Whether the model accepts thinking with type 'enabled' (extended thinking with a caller-set `budget_tokens`).

  - `created_at: string`

    RFC 3339 datetime string representing the time at which the model was released. May be set to an epoch value if the release date is unknown.

    format: date-time

  - `deprecated_at: string or null`

    RFC 3339 datetime string representing the time of the model's most recent deprecation. Populated for `deprecated` and `retired` models; `null` while the model is `active`.

    format: date-time

  - `display_name: string`

    A human-readable name for the model.

  - `lifecycle: "active" or "deprecated" or "retired"`

    The model's current lifecycle stage.

    - `active`: The model is available for use, open to new adopters, and not scheduled for retirement.
    - `deprecated`: The model remains callable for organizations with existing access, but is headed for retirement and closed to new adopters.
    - `retired`: The model is no longer available for use; inference requests naming it fail. It remains in the catalogue as the historical record of its retirement.

    default: active

    - `"active"`

    - `"deprecated"`

    - `"retired"`

  - `line: BetaModelLine or null`

    The model line this model belongs to, such as `opus` for both Claude Opus 4.5 and Claude Opus 4.6. More lines may be added. `null` when the model belongs to no line; do not infer a line from the `id`.

    - `"haiku"`

    - `"sonnet"`

    - `"opus"`

    - `"fable"`

    - `"mythos"`

  - `max_input_tokens: number or null`

    Maximum input context window size in tokens for this model.

  - `max_tokens: number or null`

    Maximum value for the `max_tokens` parameter when using this model.

  - `retires_at: string or null`

    RFC 3339 datetime string representing the model's currently scheduled retirement date. The schedule can be revised until retirement occurs; `null` while the model is `active` or while no retirement is scheduled. A past date on a `deprecated` model means retirement is overdue, not that it has occurred: `lifecycle` is the retirement signal.

    format: date-time

### Beta Model Line

- `BetaModelLine = "haiku" or "sonnet" or "opus" or 2 more`

  A Claude model line, such as `opus` or `sonnet`. More lines may be added as new values.

  - `"haiku"`

  - `"sonnet"`

  - `"opus"`

  - `"fable"`

  - `"mythos"`

### Beta Server Tools Capability

- `BetaServerToolsCapability object`

  Web search and code execution tool support, with one entry per tool.

  - `code_execution: BetaCapabilitySupport`

    Whether the model supports the code execution tool: true when the model supports at least one version of the tool, not necessarily every version.

    - `supported: boolean`

      Whether this capability is supported by the model.

  - `supported: boolean`

    Whether this capability is supported by the model.

  - `web_search: BetaCapabilitySupport`

    Whether the model supports the web search tool: true when the model supports at least one version of the tool, not necessarily every version.

### Beta Thinking Capability

- `BetaThinkingCapability object`

  Thinking capability details.

  - `supported: boolean`

    Whether this capability is supported by the model.

  - `types: BetaThinkingTypes`

    Supported thinking type configurations.

    - `adaptive: BetaCapabilitySupport`

      Whether the model accepts thinking with type 'adaptive' (the model decides whether and how much to think).

      - `supported: boolean`

        Whether this capability is supported by the model.

    - `between_tools: BetaCapabilitySupport`

      Whether the model accepts thinking with type 'between_tools' (thinking turned off, and any short progress updates the model writes between tool calls come back as thinking blocks). False exactly when a request that sends it gets a 400 from this model. A request that sends 'between_tools' can still be rejected for another reason, such as an effort level the model does not allow with thinking off.

    - `disabled: BetaCapabilitySupport`

      Whether the model accepts thinking with type 'disabled' (thinking turned off). False exactly when a request that sends it gets a 400 from this model. True on a model that does not support thinking. A request that sends 'disabled' can still be rejected for another reason, such as an effort level the model does not allow with thinking off.

    - `enabled: BetaCapabilitySupport`

      Whether the model accepts thinking with type 'enabled' (extended thinking with a caller-set `budget_tokens`).

### Beta Thinking Types

- `BetaThinkingTypes object`

  Which `thinking.type` values the model accepts on requests. Read each key on its own: for example, `enabled` can be false while `disabled` is true.

  - `adaptive: BetaCapabilitySupport`

    Whether the model accepts thinking with type 'adaptive' (the model decides whether and how much to think).

    - `supported: boolean`

      Whether this capability is supported by the model.

  - `between_tools: BetaCapabilitySupport`

    Whether the model accepts thinking with type 'between_tools' (thinking turned off, and any short progress updates the model writes between tool calls come back as thinking blocks). False exactly when a request that sends it gets a 400 from this model. A request that sends 'between_tools' can still be rejected for another reason, such as an effort level the model does not allow with thinking off.

  - `disabled: BetaCapabilitySupport`

    Whether the model accepts thinking with type 'disabled' (thinking turned off). False exactly when a request that sends it gets a 400 from this model. True on a model that does not support thinking. A request that sends 'disabled' can still be rejected for another reason, such as an effort level the model does not allow with thinking off.

  - `enabled: BetaCapabilitySupport`

    Whether the model accepts thinking with type 'enabled' (extended thinking with a caller-set `budget_tokens`).