---
title: Notices
url: https://platform.claude.com/docs/en/api/beta/compliance/review/notices
---

# Notices

## List Review Notices

**GET** `/v1/compliance/review/notices`

List Anthropic's notices to the organizations that the API key can reach, newest first by default. A notice is returned only if the API key can read every case in its `case_ids`.

To poll, store the largest `created_at` you have read, and send it as the at-or-after filter on `created_at`. Read every page, match results by `id`, and store the new largest value after the last page.

An Admin API key with the `read:compliance_review_cases` scope can call this endpoint.

### Query parameters

- `case_id: optional string`

  Return only notices whose `case_ids` include this case (`rvc_...`). A case that the API key can't read returns an empty list.

- `"created_at[gt]": optional string`

  Return only notices whose `created_at` is after this time.

  format: date-time

- `"created_at[gte]": optional string`

  Return notices whose `created_at` is at or after this time. Notices slightly older than this time are also returned, so that a poll misses no notice.

  format: date-time

- `"created_at[lt]": optional string`

  Return only notices whose `created_at` is before this time.

  format: date-time

- `"created_at[lte]": optional string`

  Return only notices whose `created_at` is at or before this time.

  format: date-time

- `limit: optional number`

  Number of notices to return per page, between 1 and 100. Defaults to 20.

  format: int32

- `order: optional BetaComplianceReviewOrder`

  Sort direction, by `created_at` and then by `id`. Defaults to `desc`.

  - `"asc"`

    Oldest first.

  - `"desc"`

    Newest first.

- `page: optional string`

  Opaque cursor from a previous response's `next_page`. Leave it out to get the first page. A cursor works only with the filters and sort order of the request that returned it.

### Headers

- `"anthropic-version": optional string`

  The version of the Claude API you want to use.

  Read more about versioning and our version history [here](https://platform.claude.com/docs/en/api/versioning?sdk=http).

- `"anthropic-beta": optional array of AnthropicBeta`

  Optional header to specify the beta version(s) you want to use.

  - `string`

  - `"computer-use-2024-10-22"`

  - `"computer-use-2025-01-24"`

  - `"output-128k-2025-02-19"`

  - `"mcp-client-2025-04-04"`

  - `"mcp-client-2025-11-20"`

  - `"dev-full-thinking-2025-05-14"`

  - `"interleaved-thinking-2025-05-14"`

  - `"code-execution-2025-05-22"`

  - `"context-1m-2025-08-07"`

  - `"context-management-2025-06-27"`

  - `"model-context-window-exceeded-2025-08-26"`

  - `"fast-mode-2026-02-01"`

  - `"output-300k-2026-03-24"`

  - `"user-profiles-2026-03-24"`

  - `"user-profiles-2026-08-18"`

  - `"user-profiles-2026-09-04"`

  - `"advisor-tool-2026-03-01"`

  - `"managed-agents-2026-04-01"`

  - `"dreaming-2026-04-21"`

  - `"thinking-token-count-2026-05-13"`

  - `"server-side-fallback-2026-06-01"`

  - `"server-side-fallback-2026-07-01"`

  - `"fallback-credit-2026-06-01"`

  - `"fallback-credit-2026-07-01"`

  - `"agent-memory-2026-07-22"`

  - `"mid-conversation-tool-changes-2026-07-01"`

  - `"compact-2026-01-12"`

  - `"computer-use-2025-11-24"`

  - `"mcp-tunnels-2026-06-22"`

  - `"structured-outputs-2025-11-13"`

  - `"task-budgets-2026-03-13"`

  - `"thinking-display-updates-2026-08-18"`

  - `"mid-conversation-output-config-2026-07-01"`

  - `"thinking-binding-controls-2026-08-01"`

  - `"mid-conversation-system-clear-at-2026-08-21"`

  - `"compact-2026-09-04"`

  - `"inline-tools-2026-09-15"`

  - `"mcp-client-2026-09-15"`

  - `"ce-plugins-2026-09-01"`

  - `"spend-limit-reads-2026-09-26"`

  - `"telemetry-destinations-2026-08-11"`

  - `"webhooks-2026-10-07"`

  - `"admin-user-sign-out-2026-10-08"`

  - `"message-threads-2026-08-12"`

  - `"analytics-usage-cost-2026-08-24"`

  - `"experimental-claude-tag-2026-10-21"`

  - `"admin-ip-allowlist-2026-10-22"`

  - `"ce-claude-code-managed-settings-2026-10-06"`

  - `"ce-connectors-2026-09-16"`

  - `"ce-project-tags-2026-10-09"`

  - `"efs-2026-10-01"`

  - `"google-managed-data-controls-2026-09-01"`

  - `"mcp-client-2026-11-21"`

  - `"platform-efs-attestation-2026-11-05"`

  - `"resumption-2026-10-08"`

  - `"thinking-display-titles-2026-12-01"`

  - `"user-profiles-billing-2026-10-01"`

### Returns

- `data: array of BetaComplianceReviewNotice`

  The notices on this page.

  - `type: "compliance_review_notice"`

    The object type, always `compliance_review_notice`.

  - `id: string`

    The unique ID of the notice (`rvn_...`).

  - `case_ids: array of string`

    The IDs of the cases that the notice is about (`rvc_...`). Empty when the notice is about the whole organization.

  - `created_at: string`

    When Anthropic sent the notice.

    format: date-time

  - `kind: BetaComplianceReviewNoticeKind`

    What kind of notice this is.

    - `BetaComplianceReviewNoticeKindResponseRequested object`

      Anthropic asks you to respond to the cases in the notice's `case_ids`.

      - `type: "response_requested"`

    - `BetaComplianceReviewNoticeKindWarning object`

      Anthropic warns the organization. If the notice needs an answer, its `message` explains how to reply.

      - `type: "warning"`

    - `BetaComplianceReviewNoticeKindQuestion object`

      Anthropic asks the organization a question. The notice's `message` explains how to reply.

      - `type: "question"`

    - `BetaComplianceReviewNoticeKindActionTaken object`

      Anthropic took an action, such as a suspension. If the notice needs an answer, its `message` explains how to reply.

      - `type: "action_taken"`

      - `action: BetaComplianceReviewNoticeAction`

        The action that Anthropic took.

        - `BetaComplianceReviewWarningLetterAction object`

          Anthropic emailed the organization a warning.

          - `type: "warning_letter"`

        - `BetaComplianceReviewOrganizationBannedAction object`

          Anthropic suspended the whole organization.

          - `type: "organization_banned"`

        - `BetaComplianceReviewOtherAction object`

          Only the notice's `message` names the action.

          - `type: "other"`

  - `message: string`

    The text of the notice.

  - `organization_id: string`

    The UUID of the organization that the notice is for.

  - `respond_by: string or null`

    The time by which Anthropic asks for an answer. Null when there is no deadline. Missing it changes nothing on a case, and the time to respond to a case can end before it.

    format: date-time

- `next_page: string or null`

  Cursor for the next page. Null on the last page.

### Example

```bash
curl https://api.anthropic.com/v1/compliance/review/notices \
    -H 'anthropic-version: 2026-10-21' \
    -H "Authorization: Bearer $ANTHROPIC_API_KEY"
```

#### Response (200)

```json
{
  "data": [
    {
      "id": "id",
      "case_ids": [
        "string"
      ],
      "created_at": "2019-12-27T18:11:19.117Z",
      "kind": {
        "type": "response_requested"
      },
      "message": "message",
      "organization_id": "organization_id",
      "respond_by": "2019-12-27T18:11:19.117Z",
      "type": "compliance_review_notice"
    }
  ],
  "next_page": "next_page"
}
```

### Example (Claude Platform on AWS)

```bash
curl https://aws-external-anthropic.$AWS_REGION.api.aws/v1/compliance/review/notices \
    -H 'anthropic-version: 2026-10-21' \
    --aws-sigv4 "aws:amz:$AWS_REGION:aws-external-anthropic" \
    --user "$AWS_ACCESS_KEY_ID:$AWS_SECRET_ACCESS_KEY" \
    -H "x-amz-security-token: $AWS_SESSION_TOKEN" \
    -H "anthropic-workspace-id: $ANTHROPIC_AWS_WORKSPACE_ID"
```

### Example (Google Cloud, Anthropic managed)

```bash
curl https://claude.googleapis.com/v1/projects/$ANTHROPIC_GOOGLE_CLOUD_PROJECT/locations/global/claudeOrganization/invoke/v1/compliance/review/notices \
    -H 'anthropic-version: 2026-10-21' \
    -H "Authorization: Bearer $(gcloud auth application-default print-access-token)"
```

## Get Review Notice

**GET** `/v1/compliance/review/notices/{notice_id}`

Read one review notice.

A notice that the API key can't list returns the same 404 as a notice that doesn't exist.

An Admin API key with the `read:compliance_review_cases` scope can call this endpoint.

### Path parameters

- `notice_id: string`

  The ID of the notice (`rvn_...`).

### Headers

- `"anthropic-version": optional string`

  The version of the Claude API you want to use.

  Read more about versioning and our version history [here](https://platform.claude.com/docs/en/api/versioning?sdk=http).

- `"anthropic-beta": optional array of AnthropicBeta`

  Optional header to specify the beta version(s) you want to use.

  - `string`

  - `"computer-use-2024-10-22"`

  - `"computer-use-2025-01-24"`

  - `"output-128k-2025-02-19"`

  - `"mcp-client-2025-04-04"`

  - `"mcp-client-2025-11-20"`

  - `"dev-full-thinking-2025-05-14"`

  - `"interleaved-thinking-2025-05-14"`

  - `"code-execution-2025-05-22"`

  - `"context-1m-2025-08-07"`

  - `"context-management-2025-06-27"`

  - `"model-context-window-exceeded-2025-08-26"`

  - `"fast-mode-2026-02-01"`

  - `"output-300k-2026-03-24"`

  - `"user-profiles-2026-03-24"`

  - `"user-profiles-2026-08-18"`

  - `"user-profiles-2026-09-04"`

  - `"advisor-tool-2026-03-01"`

  - `"managed-agents-2026-04-01"`

  - `"dreaming-2026-04-21"`

  - `"thinking-token-count-2026-05-13"`

  - `"server-side-fallback-2026-06-01"`

  - `"server-side-fallback-2026-07-01"`

  - `"fallback-credit-2026-06-01"`

  - `"fallback-credit-2026-07-01"`

  - `"agent-memory-2026-07-22"`

  - `"mid-conversation-tool-changes-2026-07-01"`

  - `"compact-2026-01-12"`

  - `"computer-use-2025-11-24"`

  - `"mcp-tunnels-2026-06-22"`

  - `"structured-outputs-2025-11-13"`

  - `"task-budgets-2026-03-13"`

  - `"thinking-display-updates-2026-08-18"`

  - `"mid-conversation-output-config-2026-07-01"`

  - `"thinking-binding-controls-2026-08-01"`

  - `"mid-conversation-system-clear-at-2026-08-21"`

  - `"compact-2026-09-04"`

  - `"inline-tools-2026-09-15"`

  - `"mcp-client-2026-09-15"`

  - `"ce-plugins-2026-09-01"`

  - `"spend-limit-reads-2026-09-26"`

  - `"telemetry-destinations-2026-08-11"`

  - `"webhooks-2026-10-07"`

  - `"admin-user-sign-out-2026-10-08"`

  - `"message-threads-2026-08-12"`

  - `"analytics-usage-cost-2026-08-24"`

  - `"experimental-claude-tag-2026-10-21"`

  - `"admin-ip-allowlist-2026-10-22"`

  - `"ce-claude-code-managed-settings-2026-10-06"`

  - `"ce-connectors-2026-09-16"`

  - `"ce-project-tags-2026-10-09"`

  - `"efs-2026-10-01"`

  - `"google-managed-data-controls-2026-09-01"`

  - `"mcp-client-2026-11-21"`

  - `"platform-efs-attestation-2026-11-05"`

  - `"resumption-2026-10-08"`

  - `"thinking-display-titles-2026-12-01"`

  - `"user-profiles-billing-2026-10-01"`

### Returns

- `BetaComplianceReviewNotice object`

  A message from Anthropic to an organization about its review cases or about the organization as a whole, such as a request to respond by a date, a warning, or a question. A notice doesn't change after Anthropic sends it.

  - `type: "compliance_review_notice"`

    The object type, always `compliance_review_notice`.

  - `id: string`

    The unique ID of the notice (`rvn_...`).

  - `case_ids: array of string`

    The IDs of the cases that the notice is about (`rvc_...`). Empty when the notice is about the whole organization.

  - `created_at: string`

    When Anthropic sent the notice.

    format: date-time

  - `kind: BetaComplianceReviewNoticeKind`

    What kind of notice this is.

    - `BetaComplianceReviewNoticeKindResponseRequested object`

      Anthropic asks you to respond to the cases in the notice's `case_ids`.

      - `type: "response_requested"`

    - `BetaComplianceReviewNoticeKindWarning object`

      Anthropic warns the organization. If the notice needs an answer, its `message` explains how to reply.

      - `type: "warning"`

    - `BetaComplianceReviewNoticeKindQuestion object`

      Anthropic asks the organization a question. The notice's `message` explains how to reply.

      - `type: "question"`

    - `BetaComplianceReviewNoticeKindActionTaken object`

      Anthropic took an action, such as a suspension. If the notice needs an answer, its `message` explains how to reply.

      - `type: "action_taken"`

      - `action: BetaComplianceReviewNoticeAction`

        The action that Anthropic took.

        - `BetaComplianceReviewWarningLetterAction object`

          Anthropic emailed the organization a warning.

          - `type: "warning_letter"`

        - `BetaComplianceReviewOrganizationBannedAction object`

          Anthropic suspended the whole organization.

          - `type: "organization_banned"`

        - `BetaComplianceReviewOtherAction object`

          Only the notice's `message` names the action.

          - `type: "other"`

  - `message: string`

    The text of the notice.

  - `organization_id: string`

    The UUID of the organization that the notice is for.

  - `respond_by: string or null`

    The time by which Anthropic asks for an answer. Null when there is no deadline. Missing it changes nothing on a case, and the time to respond to a case can end before it.

    format: date-time

### Example

```bash
curl https://api.anthropic.com/v1/compliance/review/notices/$NOTICE_ID \
    -H 'anthropic-version: 2026-10-21' \
    -H "Authorization: Bearer $ANTHROPIC_API_KEY"
```

#### Response (200)

```json
{
  "id": "id",
  "case_ids": [
    "string"
  ],
  "created_at": "2019-12-27T18:11:19.117Z",
  "kind": {
    "type": "response_requested"
  },
  "message": "message",
  "organization_id": "organization_id",
  "respond_by": "2019-12-27T18:11:19.117Z",
  "type": "compliance_review_notice"
}
```

## Domain types

### Beta Compliance Review Notice

- `BetaComplianceReviewNotice object`

  A message from Anthropic to an organization about its review cases or about the organization as a whole, such as a request to respond by a date, a warning, or a question. A notice doesn't change after Anthropic sends it.

  - `type: "compliance_review_notice"`

    The object type, always `compliance_review_notice`.

  - `id: string`

    The unique ID of the notice (`rvn_...`).

  - `case_ids: array of string`

    The IDs of the cases that the notice is about (`rvc_...`). Empty when the notice is about the whole organization.

  - `created_at: string`

    When Anthropic sent the notice.

    format: date-time

  - `kind: BetaComplianceReviewNoticeKind`

    What kind of notice this is.

    - `BetaComplianceReviewNoticeKindResponseRequested object`

      Anthropic asks you to respond to the cases in the notice's `case_ids`.

      - `type: "response_requested"`

    - `BetaComplianceReviewNoticeKindWarning object`

      Anthropic warns the organization. If the notice needs an answer, its `message` explains how to reply.

      - `type: "warning"`

    - `BetaComplianceReviewNoticeKindQuestion object`

      Anthropic asks the organization a question. The notice's `message` explains how to reply.

      - `type: "question"`

    - `BetaComplianceReviewNoticeKindActionTaken object`

      Anthropic took an action, such as a suspension. If the notice needs an answer, its `message` explains how to reply.

      - `type: "action_taken"`

      - `action: BetaComplianceReviewNoticeAction`

        The action that Anthropic took.

        - `BetaComplianceReviewWarningLetterAction object`

          Anthropic emailed the organization a warning.

          - `type: "warning_letter"`

        - `BetaComplianceReviewOrganizationBannedAction object`

          Anthropic suspended the whole organization.

          - `type: "organization_banned"`

        - `BetaComplianceReviewOtherAction object`

          Only the notice's `message` names the action.

          - `type: "other"`

  - `message: string`

    The text of the notice.

  - `organization_id: string`

    The UUID of the organization that the notice is for.

  - `respond_by: string or null`

    The time by which Anthropic asks for an answer. Null when there is no deadline. Missing it changes nothing on a case, and the time to respond to a case can end before it.

    format: date-time

### Beta Compliance Review Notice Action

- `BetaComplianceReviewNoticeAction = BetaComplianceReviewWarningLetterAction or BetaComplianceReviewOrganizationBannedAction or BetaComplianceReviewOtherAction`

  The action that an `action_taken` notice reports. New types can appear, so accept a type that you don't know.

  - `BetaComplianceReviewWarningLetterAction object`

    Anthropic emailed the organization a warning.

    - `type: "warning_letter"`

  - `BetaComplianceReviewOrganizationBannedAction object`

    Anthropic suspended the whole organization.

    - `type: "organization_banned"`

  - `BetaComplianceReviewOtherAction object`

    Only the notice's `message` names the action.

    - `type: "other"`

### Beta Compliance Review Notice Kind

- `BetaComplianceReviewNoticeKind = BetaComplianceReviewNoticeKindResponseRequested or BetaComplianceReviewNoticeKindWarning or BetaComplianceReviewNoticeKindQuestion or BetaComplianceReviewNoticeKindActionTaken`

  The kind of a review notice. New types can appear, so accept a type that you don't know.

  - `BetaComplianceReviewNoticeKindResponseRequested object`

    Anthropic asks you to respond to the cases in the notice's `case_ids`.

    - `type: "response_requested"`

  - `BetaComplianceReviewNoticeKindWarning object`

    Anthropic warns the organization. If the notice needs an answer, its `message` explains how to reply.

    - `type: "warning"`

  - `BetaComplianceReviewNoticeKindQuestion object`

    Anthropic asks the organization a question. The notice's `message` explains how to reply.

    - `type: "question"`

  - `BetaComplianceReviewNoticeKindActionTaken object`

    Anthropic took an action, such as a suspension. If the notice needs an answer, its `message` explains how to reply.

    - `type: "action_taken"`

    - `action: BetaComplianceReviewNoticeAction`

      The action that Anthropic took.

      - `BetaComplianceReviewWarningLetterAction object`

        Anthropic emailed the organization a warning.

        - `type: "warning_letter"`

      - `BetaComplianceReviewOrganizationBannedAction object`

        Anthropic suspended the whole organization.

        - `type: "organization_banned"`

      - `BetaComplianceReviewOtherAction object`

        Only the notice's `message` names the action.

        - `type: "other"`

### Beta Compliance Review Notice Kind Action Taken

- `BetaComplianceReviewNoticeKindActionTaken object`

  Anthropic took an action, such as a suspension. If the notice needs an answer, its `message` explains how to reply.

  - `type: "action_taken"`

  - `action: BetaComplianceReviewNoticeAction`

    The action that Anthropic took.

    - `BetaComplianceReviewWarningLetterAction object`

      Anthropic emailed the organization a warning.

      - `type: "warning_letter"`

    - `BetaComplianceReviewOrganizationBannedAction object`

      Anthropic suspended the whole organization.

      - `type: "organization_banned"`

    - `BetaComplianceReviewOtherAction object`

      Only the notice's `message` names the action.

      - `type: "other"`

### Beta Compliance Review Notice Kind Question

- `BetaComplianceReviewNoticeKindQuestion object`

  Anthropic asks the organization a question. The notice's `message` explains how to reply.

  - `type: "question"`

### Beta Compliance Review Notice Kind Response Requested

- `BetaComplianceReviewNoticeKindResponseRequested object`

  Anthropic asks you to respond to the cases in the notice's `case_ids`.

  - `type: "response_requested"`

### Beta Compliance Review Notice Kind Warning

- `BetaComplianceReviewNoticeKindWarning object`

  Anthropic warns the organization. If the notice needs an answer, its `message` explains how to reply.

  - `type: "warning"`

### Beta Compliance Review Other Action

- `BetaComplianceReviewOtherAction object`

  Only the notice's `message` names the action.

  - `type: "other"`