---
title: Organization
url: https://platform.claude.com/docs/en/api/beta/organization
---

# Organization

## Get Current Organization

**GET** `/v1/organizations/me`

Retrieve information about the organization associated with the authenticated API key.

### Headers

- `"anthropic-version": optional string`

  The version of the Claude API you want to use.

  Read more about versioning and our version history [here](https://platform.claude.com/docs/en/api/versioning?sdk=http).

### Returns

- `BetaOrganization object`

  - `type: "organization"`

    Object type.

    For Organizations, this is always `"organization"`.

    default: organization

  - `id: string`

    ID of the Organization.

    format: uuid

  - `name: string`

    Name of the Organization.

### Example

```bash
curl https://api.anthropic.com/v1/organizations/me \
    -H 'anthropic-version: 2026-10-21' \
    -H "Authorization: Bearer $ANTHROPIC_API_KEY"
```

#### Response (200)

```json
{
  "id": "12345678-1234-5678-1234-567812345678",
  "name": "Organization Name",
  "type": "organization"
}
```

## Domain types

### Beta Approval Required Error Details

- `BetaApprovalRequiredErrorDetails object`

  - `error_code: "approval_required"`

  - `field: string`

    The request field that needs the approval.

### Beta Human Review Not Available Error Details

- `BetaHumanReviewNotAvailableErrorDetails object`

  - `error_code: "human_review_not_available"`

### Beta Invalid Tag Value Error Details

- `BetaInvalidTagValueErrorDetails object`

  - `error_code: "invalid_tag_value"`

### Beta Legal Attestation Required Error Details

- `BetaLegalAttestationRequiredErrorDetails object`

  - `error_code: "legal_attestation_required"`

### Beta Organization

- `BetaOrganization object`

  - `type: "organization"`

    Object type.

    For Organizations, this is always `"organization"`.

    default: organization

  - `id: string`

    ID of the Organization.

    format: uuid

  - `name: string`

    Name of the Organization.

### Beta Organization Not Eligible Error Details

- `BetaOrganizationNotEligibleErrorDetails object`

  - `error_code: "organization_not_eligible"`

### Beta Organization Role

- `BetaOrganizationRole = "admin" or "billing" or "claude_code_user" or 6 more`

  - `"admin"`

  - `"billing"`

  - `"claude_code_user"`

  - `"developer"`

  - `"managed"`

  - `"membership_admin"`

  - `"owner"`

  - `"primary_owner"`

  - `"user"`

### Beta Report Page Too Large Error Details

- `BetaReportPageTooLargeErrorDetails object`

  - `error_code: "report_page_too_large"`

### Beta Too Many Report Groups Error Details

- `BetaTooManyReportGroupsErrorDetails object`

  - `error_code: "too_many_report_groups"`

## Errors

### approval_required

HTTP status 400

- `error_code: "approval_required"`

  Turning human review off needs Anthropic's approval for the organization, and the organization doesn't have it. Contact Anthropic support to request approval.

  - `details: BetaApprovalRequiredErrorDetails`

    - `error_code: "approval_required"`

    - `field: string`

      The request field that needs the approval.

### human_review_not_available

HTTP status 400

- `error_code: "human_review_not_available"`

  Human review can't be set as requested on this Workspace, so the request changed nothing. The error's `message` says what to do instead.

  - `details: BetaHumanReviewNotAvailableErrorDetails`

    - `error_code: "human_review_not_available"`

### invalid_tag_value

HTTP status 400

- `error_code: "invalid_tag_value"`

  A tag value is not a string of 1 to 256 characters with no leading or trailing whitespace, no `anthropic:` prefix in any letter case, and no control, line-break, invisible or blank-looking characters. A project's tags also take `null`, which removes a key's value.

  - `details: BetaInvalidTagValueErrorDetails`

    - `error_code: "invalid_tag_value"`

### legal_attestation_required

HTTP status 400

- `error_code: "legal_attestation_required"`

  The organization must accept legal terms each time it enables a connector, which only a signed-in owner can do, so the connector cannot be enabled through this API. An owner who enables it in claude.ai approves the Connector Request.

  - `details: BetaLegalAttestationRequiredErrorDetails`

    - `error_code: "legal_attestation_required"`

### organization_not_eligible

HTTP status 400

- `error_code: "organization_not_eligible"`

  The feature isn't offered to this organization. The error's `message` names the kind of organization or, when it names none, says to contact your Anthropic account team.

  - `details: BetaOrganizationNotEligibleErrorDetails`

    - `error_code: "organization_not_eligible"`

### report_page_too_large

HTTP status 400

- `error_code: "report_page_too_large"`

  The requested page of the report has more usage than one page can hold. Send a lower `limit` and page through the rest.

  - `details: BetaReportPageTooLargeErrorDetails`

    - `error_code: "report_page_too_large"`

### too_many_report_groups

HTTP status 400

- `error_code: "too_many_report_groups"`

  A day in the report has usage in more groups than the report can return. The error message names the endpoint to use instead.

  - `details: BetaTooManyReportGroupsErrorDetails`

    - `error_code: "too_many_report_groups"`

## Organization › API Keys

### List API Keys

**GET** `/v1/organizations/api_keys`

List API Keys

#### Query parameters

- `after_id: optional string`

  ID of the object to use as a cursor for pagination. When provided, returns the page of results immediately after this object.

- `before_id: optional string`

  ID of the object to use as a cursor for pagination. When provided, returns the page of results immediately before this object.

- `created_by_user_id: optional string`

  Filter by the ID of the User who created the object.

- `"key_types[]": optional array of BetaAPIKeyType`

  Filter by type of API key. Admin API keys are listed only if you ask for them.

  - `"legacy_admin"`

  - `"legacy_workspace"`

  - `"service_account"`

  - `"user"`

- `limit: optional number`

  Number of items to return per page.

  Defaults to `20`. Ranges from `1` to `1000`.

  default: 20, minimum: 1, maximum: 1000

- `"principal_ids[]": optional array of string`

  Filter by the ID of the user or service account that the API key acts as.
  An empty value matches the API keys that act as neither.

- `status: optional "active" or "archived" or "expired" or "inactive"`

  Filter by API key status.

  - `"active"`

  - `"archived"`

  - `"expired"`

  - `"inactive"`

- `workspace_id: optional string`

  Filter by Workspace ID.

#### Headers

- `"anthropic-version": optional string`

  The version of the Claude API you want to use.

  Read more about versioning and our version history [here](https://platform.claude.com/docs/en/api/versioning?sdk=http).

#### Returns

- `data: array of BetaAPIKey`

  - `type: "api_key"`

    Object type.

    For API Keys, this is always `"api_key"`.

    default: api_key

  - `id: string`

    ID of the API key.

  - `created_at: string`

    RFC 3339 datetime string indicating when the API Key was created.

    format: date-time

  - `created_by: BetaAPIKeyCreatedBy or null`

    The ID and type of the actor that created the API key, or `null` when the
    creator is not recorded (legacy, workload-identity-federated, or
    system-created keys).

    - `type: "service_account" or "user"`

      Type of the actor that created the object.

      - `"service_account"`

      - `"user"`

    - `id: string`

      ID of the actor that created the object.

  - `expires_at: string or null`

    RFC 3339 datetime string indicating when the API Key expires, or `null` if it never expires.

    format: date-time

  - `key_type: BetaAPIKeyType`

    Type of the API key.

    - `"user"` or `"service_account"`: acts as the user or service account in `principal`.
    - `"legacy_workspace"`: has a Workspace and no `principal`.
    - `"legacy_admin"`: an Admin API key, which has no Workspace and no `principal`.

    No type will ever need more data, because `principal` and `scope` hold it.

    - `"legacy_admin"`

    - `"legacy_workspace"`

    - `"service_account"`

    - `"user"`

  - `name: string`

    Name of the API key.

  - `partial_key_hint: string or null`

    Partially redacted hint for the API key.

  - `principal: BetaAPIKeyUserActor or BetaAPIKeyServiceAccountActor or null`

    The principal the API key acts as (a User or a Service Account), or `null` if the API key is not bound to a principal.

    - `BetaAPIKeyUserActor object`

      - `type: "user_actor"`

        Principal type. Always `"user_actor"` for a User.

        default: user_actor

      - `user_id: string`

        ID of the User the API key acts as.

    - `BetaAPIKeyServiceAccountActor object`

      - `type: "service_account_actor"`

        Principal type. Always `"service_account_actor"` for a Service Account.

        default: service_account_actor

      - `service_account_id: string`

        ID of the Service Account the API key acts as.

  - `scope: BetaAPIKeyOrganizationScope or BetaAPIKeyWorkspaceScope`

    Where the API key belongs: its Workspace (`{"type": "workspace", "workspace_id": "wrkspc_..."}`, with the Workspace's real ID even when it is the organization's default Workspace), or the organization (`{"type": "organization"}`) for an Admin API key or a principal-bound API key that has no Workspace.

    - `BetaAPIKeyOrganizationScope object`

      - `type: "organization"`

        Scope type. Always `"organization"`: the API key has no Workspace. Only a principal-bound API key or an Admin API key can have this scope.

        default: organization

    - `BetaAPIKeyWorkspaceScope object`

      - `type: "workspace"`

        Scope type. Always `"workspace"`: the API key belongs to one Workspace.

        default: workspace

      - `workspace_id: string`

        ID of the Workspace the API key belongs to, including when it is the organization's default Workspace.

  - `status: "active" or "archived" or "expired" or "inactive"`

    Status of the API key.

    - `"active"`

    - `"archived"`

    - `"expired"`

    - `"inactive"`

- `first_id: string or null`

  First ID in the `data` list. Can be used as the `before_id` for the previous page.

- `has_more: boolean`

  Indicates if there are more results in the requested page direction.

- `last_id: string or null`

  Last ID in the `data` list. Can be used as the `after_id` for the next page.

#### Example

```bash
curl https://api.anthropic.com/v1/organizations/api_keys \
    -H 'anthropic-version: 2026-10-21' \
    -H "Authorization: Bearer $ANTHROPIC_API_KEY"
```

##### Response (200)

```json
{
  "data": [
    {
      "id": "apikey_01BcDeFgHjKmNpQrStUvWxYz",
      "created_at": "2024-10-30T23:58:27.427722Z",
      "created_by": {
        "id": "user_01WxYzAbCdEfGhJkMnPqRsTu",
        "type": "user"
      },
      "expires_at": "2024-10-30T23:58:27.427722Z",
      "key_type": "user",
      "name": "Developer Key",
      "partial_key_hint": "sk-ant-api03-R2D...igAA",
      "principal": {
        "type": "user_actor",
        "user_id": "user_01WxYzAbCdEfGhJkMnPqRsTu"
      },
      "scope": {
        "type": "workspace",
        "workspace_id": "wrkspc_01AbCdEfGhJkLmNpQrStUvWx"
      },
      "status": "active",
      "type": "api_key"
    }
  ],
  "first_id": "first_id",
  "has_more": true,
  "last_id": "last_id"
}
```

### Retrieve API Key (Admin API)

**GET** `/v1/organizations/api_keys/{api_key_id}`

Retrieve information about a single API key in your organization, looked up by its ID. This Admin API endpoint requires an Admin API key, is intended for programmatic key management, and never returns the key's secret value. To view or create your own API keys, go to [API keys](https://platform.claude.com/keys/api-keys) in the Claude Console.

#### Path parameters

- `api_key_id: string`

  ID of the API key.

#### Headers

- `"anthropic-version": optional string`

  The version of the Claude API you want to use.

  Read more about versioning and our version history [here](https://platform.claude.com/docs/en/api/versioning?sdk=http).

#### Returns

- `BetaAPIKey object`

  - `type: "api_key"`

    Object type.

    For API Keys, this is always `"api_key"`.

    default: api_key

  - `id: string`

    ID of the API key.

  - `created_at: string`

    RFC 3339 datetime string indicating when the API Key was created.

    format: date-time

  - `created_by: BetaAPIKeyCreatedBy or null`

    The ID and type of the actor that created the API key, or `null` when the
    creator is not recorded (legacy, workload-identity-federated, or
    system-created keys).

    - `type: "service_account" or "user"`

      Type of the actor that created the object.

      - `"service_account"`

      - `"user"`

    - `id: string`

      ID of the actor that created the object.

  - `expires_at: string or null`

    RFC 3339 datetime string indicating when the API Key expires, or `null` if it never expires.

    format: date-time

  - `key_type: BetaAPIKeyType`

    Type of the API key.

    - `"user"` or `"service_account"`: acts as the user or service account in `principal`.
    - `"legacy_workspace"`: has a Workspace and no `principal`.
    - `"legacy_admin"`: an Admin API key, which has no Workspace and no `principal`.

    No type will ever need more data, because `principal` and `scope` hold it.

    - `"legacy_admin"`

    - `"legacy_workspace"`

    - `"service_account"`

    - `"user"`

  - `name: string`

    Name of the API key.

  - `partial_key_hint: string or null`

    Partially redacted hint for the API key.

  - `principal: BetaAPIKeyUserActor or BetaAPIKeyServiceAccountActor or null`

    The principal the API key acts as (a User or a Service Account), or `null` if the API key is not bound to a principal.

    - `BetaAPIKeyUserActor object`

      - `type: "user_actor"`

        Principal type. Always `"user_actor"` for a User.

        default: user_actor

      - `user_id: string`

        ID of the User the API key acts as.

    - `BetaAPIKeyServiceAccountActor object`

      - `type: "service_account_actor"`

        Principal type. Always `"service_account_actor"` for a Service Account.

        default: service_account_actor

      - `service_account_id: string`

        ID of the Service Account the API key acts as.

  - `scope: BetaAPIKeyOrganizationScope or BetaAPIKeyWorkspaceScope`

    Where the API key belongs: its Workspace (`{"type": "workspace", "workspace_id": "wrkspc_..."}`, with the Workspace's real ID even when it is the organization's default Workspace), or the organization (`{"type": "organization"}`) for an Admin API key or a principal-bound API key that has no Workspace.

    - `BetaAPIKeyOrganizationScope object`

      - `type: "organization"`

        Scope type. Always `"organization"`: the API key has no Workspace. Only a principal-bound API key or an Admin API key can have this scope.

        default: organization

    - `BetaAPIKeyWorkspaceScope object`

      - `type: "workspace"`

        Scope type. Always `"workspace"`: the API key belongs to one Workspace.

        default: workspace

      - `workspace_id: string`

        ID of the Workspace the API key belongs to, including when it is the organization's default Workspace.

  - `status: "active" or "archived" or "expired" or "inactive"`

    Status of the API key.

    - `"active"`

    - `"archived"`

    - `"expired"`

    - `"inactive"`

#### Example

```bash
curl https://api.anthropic.com/v1/organizations/api_keys/$API_KEY_ID \
    -H 'anthropic-version: 2026-10-21' \
    -H "Authorization: Bearer $ANTHROPIC_API_KEY"
```

##### Response (200)

```json
{
  "id": "apikey_01BcDeFgHjKmNpQrStUvWxYz",
  "created_at": "2024-10-30T23:58:27.427722Z",
  "created_by": {
    "id": "user_01WxYzAbCdEfGhJkMnPqRsTu",
    "type": "user"
  },
  "expires_at": "2024-10-30T23:58:27.427722Z",
  "key_type": "user",
  "name": "Developer Key",
  "partial_key_hint": "sk-ant-api03-R2D...igAA",
  "principal": {
    "type": "user_actor",
    "user_id": "user_01WxYzAbCdEfGhJkMnPqRsTu"
  },
  "scope": {
    "type": "workspace",
    "workspace_id": "wrkspc_01AbCdEfGhJkLmNpQrStUvWx"
  },
  "status": "active",
  "type": "api_key"
}
```

### Update API Key

**POST** `/v1/organizations/api_keys/{api_key_id}`

Update API Key

#### Path parameters

- `api_key_id: string`

  ID of the API key.

#### Headers

- `"anthropic-version": optional string`

  The version of the Claude API you want to use.

  Read more about versioning and our version history [here](https://platform.claude.com/docs/en/api/versioning?sdk=http).

#### Body parameters

- `name: optional string or null`

  Name of the API key.

  minLength: 1, maxLength: 500

- `status: optional "active" or "archived" or "inactive" or null`

  Status of the API key.

  - `"active"`

  - `"archived"`

  - `"inactive"`

#### Returns

- `BetaAPIKey object`

  - `type: "api_key"`

    Object type.

    For API Keys, this is always `"api_key"`.

    default: api_key

  - `id: string`

    ID of the API key.

  - `created_at: string`

    RFC 3339 datetime string indicating when the API Key was created.

    format: date-time

  - `created_by: BetaAPIKeyCreatedBy or null`

    The ID and type of the actor that created the API key, or `null` when the
    creator is not recorded (legacy, workload-identity-federated, or
    system-created keys).

    - `type: "service_account" or "user"`

      Type of the actor that created the object.

      - `"service_account"`

      - `"user"`

    - `id: string`

      ID of the actor that created the object.

  - `expires_at: string or null`

    RFC 3339 datetime string indicating when the API Key expires, or `null` if it never expires.

    format: date-time

  - `key_type: BetaAPIKeyType`

    Type of the API key.

    - `"user"` or `"service_account"`: acts as the user or service account in `principal`.
    - `"legacy_workspace"`: has a Workspace and no `principal`.
    - `"legacy_admin"`: an Admin API key, which has no Workspace and no `principal`.

    No type will ever need more data, because `principal` and `scope` hold it.

    - `"legacy_admin"`

    - `"legacy_workspace"`

    - `"service_account"`

    - `"user"`

  - `name: string`

    Name of the API key.

  - `partial_key_hint: string or null`

    Partially redacted hint for the API key.

  - `principal: BetaAPIKeyUserActor or BetaAPIKeyServiceAccountActor or null`

    The principal the API key acts as (a User or a Service Account), or `null` if the API key is not bound to a principal.

    - `BetaAPIKeyUserActor object`

      - `type: "user_actor"`

        Principal type. Always `"user_actor"` for a User.

        default: user_actor

      - `user_id: string`

        ID of the User the API key acts as.

    - `BetaAPIKeyServiceAccountActor object`

      - `type: "service_account_actor"`

        Principal type. Always `"service_account_actor"` for a Service Account.

        default: service_account_actor

      - `service_account_id: string`

        ID of the Service Account the API key acts as.

  - `scope: BetaAPIKeyOrganizationScope or BetaAPIKeyWorkspaceScope`

    Where the API key belongs: its Workspace (`{"type": "workspace", "workspace_id": "wrkspc_..."}`, with the Workspace's real ID even when it is the organization's default Workspace), or the organization (`{"type": "organization"}`) for an Admin API key or a principal-bound API key that has no Workspace.

    - `BetaAPIKeyOrganizationScope object`

      - `type: "organization"`

        Scope type. Always `"organization"`: the API key has no Workspace. Only a principal-bound API key or an Admin API key can have this scope.

        default: organization

    - `BetaAPIKeyWorkspaceScope object`

      - `type: "workspace"`

        Scope type. Always `"workspace"`: the API key belongs to one Workspace.

        default: workspace

      - `workspace_id: string`

        ID of the Workspace the API key belongs to, including when it is the organization's default Workspace.

  - `status: "active" or "archived" or "expired" or "inactive"`

    Status of the API key.

    - `"active"`

    - `"archived"`

    - `"expired"`

    - `"inactive"`

#### Errors

Any method can also return the general [HTTP errors](https://platform.claude.com/docs/en/api/errors?sdk=http).

Each code below is the value of `error.details.error_code` in the response body.

- `org_api_key_limit_exceeded` (HTTP status 400)

  The organization has reached its limit of active API keys.

- `workspace_api_key_limit_exceeded` (HTTP status 400)

  The workspace has reached its limit of active API keys.

- `api_key_requester_unconfirmed` (HTTP status 403)

  The API could not confirm that this request came from your organization, so it refused a change to an API key. If you were updating an API key, the key did not change. If you were archiving a service account, it is archived, but some of its API keys are not. If you were removing a user, they are still a member, but they may be signed out and some of their API keys may be turned off. It is safe to send the same request again. If the error continues, contact Anthropic support and give them the `request_id` from this response.

- `sandbox_egress_restricted` (HTTP status 403)

  The request came from a Claude sandbox with restricted network access, which is not allowed to make this request. Send it from outside the sandbox, or from a sandbox with unrestricted network access.

#### Example

```bash
curl https://api.anthropic.com/v1/organizations/api_keys/$API_KEY_ID \
    -H 'Content-Type: application/json' \
    -H 'anthropic-version: 2026-10-21' \
    -H "Authorization: Bearer $ANTHROPIC_API_KEY" \
    -d '{}'
```

##### Response (200)

```json
{
  "id": "apikey_01BcDeFgHjKmNpQrStUvWxYz",
  "created_at": "2024-10-30T23:58:27.427722Z",
  "created_by": {
    "id": "user_01WxYzAbCdEfGhJkMnPqRsTu",
    "type": "user"
  },
  "expires_at": "2024-10-30T23:58:27.427722Z",
  "key_type": "user",
  "name": "Developer Key",
  "partial_key_hint": "sk-ant-api03-R2D...igAA",
  "principal": {
    "type": "user_actor",
    "user_id": "user_01WxYzAbCdEfGhJkMnPqRsTu"
  },
  "scope": {
    "type": "workspace",
    "workspace_id": "wrkspc_01AbCdEfGhJkLmNpQrStUvWx"
  },
  "status": "active",
  "type": "api_key"
}
```

### Enable API Key

**POST** `/v1/organizations/api_keys/{api_key_id}/enable`

Turn a disabled API key back on.

Its `status` becomes `active`. An archived or expired API key can't be turned back
on, and a disabled Admin API key can be turned back on only in the Console.

#### Path parameters

- `api_key_id: string`

  ID of the API key.

#### Headers

- `"anthropic-version": optional string`

  The version of the Claude API you want to use.

  Read more about versioning and our version history [here](https://platform.claude.com/docs/en/api/versioning?sdk=http).

#### Returns

- `BetaAPIKey object`

  - `type: "api_key"`

    Object type.

    For API Keys, this is always `"api_key"`.

    default: api_key

  - `id: string`

    ID of the API key.

  - `created_at: string`

    RFC 3339 datetime string indicating when the API Key was created.

    format: date-time

  - `created_by: BetaAPIKeyCreatedBy or null`

    The ID and type of the actor that created the API key, or `null` when the
    creator is not recorded (legacy, workload-identity-federated, or
    system-created keys).

    - `type: "service_account" or "user"`

      Type of the actor that created the object.

      - `"service_account"`

      - `"user"`

    - `id: string`

      ID of the actor that created the object.

  - `expires_at: string or null`

    RFC 3339 datetime string indicating when the API Key expires, or `null` if it never expires.

    format: date-time

  - `key_type: BetaAPIKeyType`

    Type of the API key.

    - `"user"` or `"service_account"`: acts as the user or service account in `principal`.
    - `"legacy_workspace"`: has a Workspace and no `principal`.
    - `"legacy_admin"`: an Admin API key, which has no Workspace and no `principal`.

    No type will ever need more data, because `principal` and `scope` hold it.

    - `"legacy_admin"`

    - `"legacy_workspace"`

    - `"service_account"`

    - `"user"`

  - `name: string`

    Name of the API key.

  - `partial_key_hint: string or null`

    Partially redacted hint for the API key.

  - `principal: BetaAPIKeyUserActor or BetaAPIKeyServiceAccountActor or null`

    The principal the API key acts as (a User or a Service Account), or `null` if the API key is not bound to a principal.

    - `BetaAPIKeyUserActor object`

      - `type: "user_actor"`

        Principal type. Always `"user_actor"` for a User.

        default: user_actor

      - `user_id: string`

        ID of the User the API key acts as.

    - `BetaAPIKeyServiceAccountActor object`

      - `type: "service_account_actor"`

        Principal type. Always `"service_account_actor"` for a Service Account.

        default: service_account_actor

      - `service_account_id: string`

        ID of the Service Account the API key acts as.

  - `scope: BetaAPIKeyOrganizationScope or BetaAPIKeyWorkspaceScope`

    Where the API key belongs: its Workspace (`{"type": "workspace", "workspace_id": "wrkspc_..."}`, with the Workspace's real ID even when it is the organization's default Workspace), or the organization (`{"type": "organization"}`) for an Admin API key or a principal-bound API key that has no Workspace.

    - `BetaAPIKeyOrganizationScope object`

      - `type: "organization"`

        Scope type. Always `"organization"`: the API key has no Workspace. Only a principal-bound API key or an Admin API key can have this scope.

        default: organization

    - `BetaAPIKeyWorkspaceScope object`

      - `type: "workspace"`

        Scope type. Always `"workspace"`: the API key belongs to one Workspace.

        default: workspace

      - `workspace_id: string`

        ID of the Workspace the API key belongs to, including when it is the organization's default Workspace.

  - `status: "active" or "archived" or "expired" or "inactive"`

    Status of the API key.

    - `"active"`

    - `"archived"`

    - `"expired"`

    - `"inactive"`

#### Errors

Any method can also return the general [HTTP errors](https://platform.claude.com/docs/en/api/errors?sdk=http).

Each code below is the value of `error.details.error_code` in the response body.

- `org_api_key_limit_exceeded` (HTTP status 400)

  The organization has reached its limit of active API keys.

- `workspace_api_key_limit_exceeded` (HTTP status 400)

  The workspace has reached its limit of active API keys.

- `api_key_requester_unconfirmed` (HTTP status 403)

  The API could not confirm that this request came from your organization, so it refused a change to an API key. If you were updating an API key, the key did not change. If you were archiving a service account, it is archived, but some of its API keys are not. If you were removing a user, they are still a member, but they may be signed out and some of their API keys may be turned off. It is safe to send the same request again. If the error continues, contact Anthropic support and give them the `request_id` from this response.

- `sandbox_egress_restricted` (HTTP status 403)

  The request came from a Claude sandbox with restricted network access, which is not allowed to make this request. Send it from outside the sandbox, or from a sandbox with unrestricted network access.

#### Example

```bash
curl https://api.anthropic.com/v1/organizations/api_keys/$API_KEY_ID/enable \
    -X POST \
    -H 'Content-Length: 0' \
    -H 'anthropic-version: 2026-10-21' \
    -H "Authorization: Bearer $ANTHROPIC_API_KEY"
```

##### Response (200)

```json
{
  "id": "apikey_01BcDeFgHjKmNpQrStUvWxYz",
  "created_at": "2024-10-30T23:58:27.427722Z",
  "created_by": {
    "id": "user_01WxYzAbCdEfGhJkMnPqRsTu",
    "type": "user"
  },
  "expires_at": "2024-10-30T23:58:27.427722Z",
  "key_type": "user",
  "name": "Developer Key",
  "partial_key_hint": "sk-ant-api03-R2D...igAA",
  "principal": {
    "type": "user_actor",
    "user_id": "user_01WxYzAbCdEfGhJkMnPqRsTu"
  },
  "scope": {
    "type": "workspace",
    "workspace_id": "wrkspc_01AbCdEfGhJkLmNpQrStUvWx"
  },
  "status": "active",
  "type": "api_key"
}
```

### Disable API Key

**POST** `/v1/organizations/api_keys/{api_key_id}/disable`

Turn an API key off until it's enabled again.

Its `status` becomes `inactive`, and requests that use it are refused.

#### Path parameters

- `api_key_id: string`

  ID of the API key.

#### Headers

- `"anthropic-version": optional string`

  The version of the Claude API you want to use.

  Read more about versioning and our version history [here](https://platform.claude.com/docs/en/api/versioning?sdk=http).

#### Returns

- `BetaAPIKey object`

  - `type: "api_key"`

    Object type.

    For API Keys, this is always `"api_key"`.

    default: api_key

  - `id: string`

    ID of the API key.

  - `created_at: string`

    RFC 3339 datetime string indicating when the API Key was created.

    format: date-time

  - `created_by: BetaAPIKeyCreatedBy or null`

    The ID and type of the actor that created the API key, or `null` when the
    creator is not recorded (legacy, workload-identity-federated, or
    system-created keys).

    - `type: "service_account" or "user"`

      Type of the actor that created the object.

      - `"service_account"`

      - `"user"`

    - `id: string`

      ID of the actor that created the object.

  - `expires_at: string or null`

    RFC 3339 datetime string indicating when the API Key expires, or `null` if it never expires.

    format: date-time

  - `key_type: BetaAPIKeyType`

    Type of the API key.

    - `"user"` or `"service_account"`: acts as the user or service account in `principal`.
    - `"legacy_workspace"`: has a Workspace and no `principal`.
    - `"legacy_admin"`: an Admin API key, which has no Workspace and no `principal`.

    No type will ever need more data, because `principal` and `scope` hold it.

    - `"legacy_admin"`

    - `"legacy_workspace"`

    - `"service_account"`

    - `"user"`

  - `name: string`

    Name of the API key.

  - `partial_key_hint: string or null`

    Partially redacted hint for the API key.

  - `principal: BetaAPIKeyUserActor or BetaAPIKeyServiceAccountActor or null`

    The principal the API key acts as (a User or a Service Account), or `null` if the API key is not bound to a principal.

    - `BetaAPIKeyUserActor object`

      - `type: "user_actor"`

        Principal type. Always `"user_actor"` for a User.

        default: user_actor

      - `user_id: string`

        ID of the User the API key acts as.

    - `BetaAPIKeyServiceAccountActor object`

      - `type: "service_account_actor"`

        Principal type. Always `"service_account_actor"` for a Service Account.

        default: service_account_actor

      - `service_account_id: string`

        ID of the Service Account the API key acts as.

  - `scope: BetaAPIKeyOrganizationScope or BetaAPIKeyWorkspaceScope`

    Where the API key belongs: its Workspace (`{"type": "workspace", "workspace_id": "wrkspc_..."}`, with the Workspace's real ID even when it is the organization's default Workspace), or the organization (`{"type": "organization"}`) for an Admin API key or a principal-bound API key that has no Workspace.

    - `BetaAPIKeyOrganizationScope object`

      - `type: "organization"`

        Scope type. Always `"organization"`: the API key has no Workspace. Only a principal-bound API key or an Admin API key can have this scope.

        default: organization

    - `BetaAPIKeyWorkspaceScope object`

      - `type: "workspace"`

        Scope type. Always `"workspace"`: the API key belongs to one Workspace.

        default: workspace

      - `workspace_id: string`

        ID of the Workspace the API key belongs to, including when it is the organization's default Workspace.

  - `status: "active" or "archived" or "expired" or "inactive"`

    Status of the API key.

    - `"active"`

    - `"archived"`

    - `"expired"`

    - `"inactive"`

#### Errors

Any method can also return the general [HTTP errors](https://platform.claude.com/docs/en/api/errors?sdk=http).

Each code below is the value of `error.details.error_code` in the response body.

- `api_key_requester_unconfirmed` (HTTP status 403)

  The API could not confirm that this request came from your organization, so it refused a change to an API key. If you were updating an API key, the key did not change. If you were archiving a service account, it is archived, but some of its API keys are not. If you were removing a user, they are still a member, but they may be signed out and some of their API keys may be turned off. It is safe to send the same request again. If the error continues, contact Anthropic support and give them the `request_id` from this response.

- `sandbox_egress_restricted` (HTTP status 403)

  The request came from a Claude sandbox with restricted network access, which is not allowed to make this request. Send it from outside the sandbox, or from a sandbox with unrestricted network access.

#### Example

```bash
curl https://api.anthropic.com/v1/organizations/api_keys/$API_KEY_ID/disable \
    -X POST \
    -H 'Content-Length: 0' \
    -H 'anthropic-version: 2026-10-21' \
    -H "Authorization: Bearer $ANTHROPIC_API_KEY"
```

##### Response (200)

```json
{
  "id": "apikey_01BcDeFgHjKmNpQrStUvWxYz",
  "created_at": "2024-10-30T23:58:27.427722Z",
  "created_by": {
    "id": "user_01WxYzAbCdEfGhJkMnPqRsTu",
    "type": "user"
  },
  "expires_at": "2024-10-30T23:58:27.427722Z",
  "key_type": "user",
  "name": "Developer Key",
  "partial_key_hint": "sk-ant-api03-R2D...igAA",
  "principal": {
    "type": "user_actor",
    "user_id": "user_01WxYzAbCdEfGhJkMnPqRsTu"
  },
  "scope": {
    "type": "workspace",
    "workspace_id": "wrkspc_01AbCdEfGhJkLmNpQrStUvWx"
  },
  "status": "active",
  "type": "api_key"
}
```

### Revoke API Key

**POST** `/v1/organizations/api_keys/{api_key_id}/revoke`

Turn an API key off for good. This can't be undone.

Its `status` becomes `archived`, and requests that use it are refused. If this
returns a 5xx error, the API key might still work, so send the request again.

#### Path parameters

- `api_key_id: string`

  ID of the API key.

#### Headers

- `"anthropic-version": optional string`

  The version of the Claude API you want to use.

  Read more about versioning and our version history [here](https://platform.claude.com/docs/en/api/versioning?sdk=http).

#### Returns

- `BetaAPIKey object`

  - `type: "api_key"`

    Object type.

    For API Keys, this is always `"api_key"`.

    default: api_key

  - `id: string`

    ID of the API key.

  - `created_at: string`

    RFC 3339 datetime string indicating when the API Key was created.

    format: date-time

  - `created_by: BetaAPIKeyCreatedBy or null`

    The ID and type of the actor that created the API key, or `null` when the
    creator is not recorded (legacy, workload-identity-federated, or
    system-created keys).

    - `type: "service_account" or "user"`

      Type of the actor that created the object.

      - `"service_account"`

      - `"user"`

    - `id: string`

      ID of the actor that created the object.

  - `expires_at: string or null`

    RFC 3339 datetime string indicating when the API Key expires, or `null` if it never expires.

    format: date-time

  - `key_type: BetaAPIKeyType`

    Type of the API key.

    - `"user"` or `"service_account"`: acts as the user or service account in `principal`.
    - `"legacy_workspace"`: has a Workspace and no `principal`.
    - `"legacy_admin"`: an Admin API key, which has no Workspace and no `principal`.

    No type will ever need more data, because `principal` and `scope` hold it.

    - `"legacy_admin"`

    - `"legacy_workspace"`

    - `"service_account"`

    - `"user"`

  - `name: string`

    Name of the API key.

  - `partial_key_hint: string or null`

    Partially redacted hint for the API key.

  - `principal: BetaAPIKeyUserActor or BetaAPIKeyServiceAccountActor or null`

    The principal the API key acts as (a User or a Service Account), or `null` if the API key is not bound to a principal.

    - `BetaAPIKeyUserActor object`

      - `type: "user_actor"`

        Principal type. Always `"user_actor"` for a User.

        default: user_actor

      - `user_id: string`

        ID of the User the API key acts as.

    - `BetaAPIKeyServiceAccountActor object`

      - `type: "service_account_actor"`

        Principal type. Always `"service_account_actor"` for a Service Account.

        default: service_account_actor

      - `service_account_id: string`

        ID of the Service Account the API key acts as.

  - `scope: BetaAPIKeyOrganizationScope or BetaAPIKeyWorkspaceScope`

    Where the API key belongs: its Workspace (`{"type": "workspace", "workspace_id": "wrkspc_..."}`, with the Workspace's real ID even when it is the organization's default Workspace), or the organization (`{"type": "organization"}`) for an Admin API key or a principal-bound API key that has no Workspace.

    - `BetaAPIKeyOrganizationScope object`

      - `type: "organization"`

        Scope type. Always `"organization"`: the API key has no Workspace. Only a principal-bound API key or an Admin API key can have this scope.

        default: organization

    - `BetaAPIKeyWorkspaceScope object`

      - `type: "workspace"`

        Scope type. Always `"workspace"`: the API key belongs to one Workspace.

        default: workspace

      - `workspace_id: string`

        ID of the Workspace the API key belongs to, including when it is the organization's default Workspace.

  - `status: "active" or "archived" or "expired" or "inactive"`

    Status of the API key.

    - `"active"`

    - `"archived"`

    - `"expired"`

    - `"inactive"`

#### Errors

Any method can also return the general [HTTP errors](https://platform.claude.com/docs/en/api/errors?sdk=http).

Each code below is the value of `error.details.error_code` in the response body.

- `api_key_requester_unconfirmed` (HTTP status 403)

  The API could not confirm that this request came from your organization, so it refused a change to an API key. If you were updating an API key, the key did not change. If you were archiving a service account, it is archived, but some of its API keys are not. If you were removing a user, they are still a member, but they may be signed out and some of their API keys may be turned off. It is safe to send the same request again. If the error continues, contact Anthropic support and give them the `request_id` from this response.

- `sandbox_egress_restricted` (HTTP status 403)

  The request came from a Claude sandbox with restricted network access, which is not allowed to make this request. Send it from outside the sandbox, or from a sandbox with unrestricted network access.

#### Example

```bash
curl https://api.anthropic.com/v1/organizations/api_keys/$API_KEY_ID/revoke \
    -X POST \
    -H 'Content-Length: 0' \
    -H 'anthropic-version: 2026-10-21' \
    -H "Authorization: Bearer $ANTHROPIC_API_KEY"
```

##### Response (200)

```json
{
  "id": "apikey_01BcDeFgHjKmNpQrStUvWxYz",
  "created_at": "2024-10-30T23:58:27.427722Z",
  "created_by": {
    "id": "user_01WxYzAbCdEfGhJkMnPqRsTu",
    "type": "user"
  },
  "expires_at": "2024-10-30T23:58:27.427722Z",
  "key_type": "user",
  "name": "Developer Key",
  "partial_key_hint": "sk-ant-api03-R2D...igAA",
  "principal": {
    "type": "user_actor",
    "user_id": "user_01WxYzAbCdEfGhJkMnPqRsTu"
  },
  "scope": {
    "type": "workspace",
    "workspace_id": "wrkspc_01AbCdEfGhJkLmNpQrStUvWx"
  },
  "status": "active",
  "type": "api_key"
}
```

## Organization › External Keys

### Create External Key

**POST** `/v1/organizations/external_keys`

Create an external key config owned by the caller's organization.

#### Headers

- `"anthropic-version": optional string`

  The version of the Claude API you want to use.

  Read more about versioning and our version history [here](https://platform.claude.com/docs/en/api/versioning?sdk=http).

#### Body parameters

- `provider_config: BetaAWSExternalKeyConfig or BetaGCPExternalKeyConfig or BetaAzureExternalKeyConfigParam`

  KMS provider identity and auth coordinates.

  - `BetaAWSExternalKeyConfig object`

    - `type: "aws"`

    - `kms_arn: string`

      Full ARN of the AWS KMS key. On Claude Platform on AWS, alias ARNs are rejected, and your organization's own key must be a single-Region key.

      maxLength: 2048

    - `region: optional string or null`

      AWS region. Derived from `kms_arn` if omitted.

    - `role_arn: optional string or null`

      **Deprecated**: Leave this field out.

      IAM role ARN. This field is ignored.

  - `BetaGCPExternalKeyConfig object`

    - `type: "gcp"`

    - `key_name: string`

      Full resource name of the Cloud KMS key.

  - `BetaAzureExternalKeyConfigParam object`

    Azure Key Vault provider configuration.

    - `type: "azure"`

    - `key_name: string`

      Name of the key within the vault.

    - `tenant_id: string`

      Azure AD tenant ID.

    - `vault_uri: string`

      Key Vault data-plane URI — `https://{vault-name}.vault.azure.net` or `https://{hsm-name}.managedhsm.azure.net`.

    - `client_id: optional string or null`

      Azure AD application (client) ID. Omit to use Anthropic's multitenant app. Provide only if using a single-tenant app registration in the customer's directory.

- `display_name: optional string or null`

  Human-friendly display name.

  minLength: 1, maxLength: 255

- `geo: optional "us"`

  Data residency geo. Only `us` is supported.

- `user_profile_id: optional string or null`

  ID of a user profile to bind the key to. A user profile represents one of your customers: bind a customer's key to that customer's user profile. A key bound to a user profile can only be attached to a Workspace that has the same user profile, and the binding cannot be changed later. Omit this field only for your organization's own key, never a customer's. A key created without a user profile ID can't be attached to a Workspace that has a user profile, and you can't add one to the key later.

#### Returns

- `BetaExternalKey object`

  CMEK external key config belonging to the caller's organization.

  Configs are organization-scoped. Workspaces attach to a config; once any
  workspace references it, the provider fields become effectively immutable
  (existing encrypted data needs the config for decrypt).

  - `type: "external_key"`

    default: external_key

  - `id: string`

    Identifier of the external key config: a tagged ID prefixed `ekey_`, or, on Claude Platform on AWS, an AWS KMS key's ARN.

  - `attachment: BetaExternalKeyAttachedAttachment or BetaExternalKeyUnattachedAttachment`

    Whether any workspace uses this config to encrypt its data — counting live and archived workspaces (an archived workspace's data remains encrypted under the config), excluding deleted ones. Only an attached config is used by the encryption path; an `unattached` config is inert and can be deleted.

    - `BetaExternalKeyAttachedAttachment object`

      - `type: "attached"`

        default: attached

    - `BetaExternalKeyUnattachedAttachment object`

      - `type: "unattached"`

        default: unattached

  - `created_at: string`

    format: date-time

  - `display_name: string or null`

    Human-friendly display name. Null if none was set.

  - `geo: string`

    Data residency geo. Selects the region this key is used in.

  - `provider_config: BetaAWSExternalKeyConfig or BetaGCPExternalKeyConfig or BetaAzureExternalKeyConfig`

    KMS provider identity and auth coordinates.

    - `BetaAWSExternalKeyConfig object`

      - `type: "aws"`

      - `kms_arn: string`

        Full ARN of the AWS KMS key. On Claude Platform on AWS, alias ARNs are rejected, and your organization's own key must be a single-Region key.

        maxLength: 2048

      - `region: optional string or null`

        AWS region. Derived from `kms_arn` if omitted.

      - `role_arn: optional string or null`

        **Deprecated**: Leave this field out.

        IAM role ARN. This field is ignored.

    - `BetaGCPExternalKeyConfig object`

      - `type: "gcp"`

      - `key_name: string`

        Full resource name of the Cloud KMS key.

    - `BetaAzureExternalKeyConfig object`

      - `type: "azure"`

      - `key_name: string`

        Name of the key within the vault.

      - `tenant_id: string`

        Azure AD tenant ID.

      - `vault_uri: string`

        Key Vault data-plane URI — `https://{vault-name}.vault.azure.net` or `https://{hsm-name}.managedhsm.azure.net`.

      - `client_id: optional string or null`

        Azure AD application (client) ID. Omit to use Anthropic's multitenant app. Provide only if using a single-tenant app registration in the customer's directory.

  - `updated_at: string`

    format: date-time

  - `user_profile_id: string or null`

    ID of the user profile the key is bound to, or null if the key is not bound to one. A key bound to a user profile can only be attached to a Workspace that has the same user profile. A key that isn't bound can only be attached to a Workspace that has no user profile.

#### Errors

Any method can also return the general [HTTP errors](https://platform.claude.com/docs/en/api/errors?sdk=http).

Each code below is the value of `error.details.error_code` in the response body.

- `user_profile_not_found` (HTTP status 400)

  The request depends on a user profile that does not exist in the organization or is no longer active. The request either names this user profile by ID, or names a resource, such as an External Key, that is bound to it.

- `sandbox_egress_restricted` (HTTP status 403)

  The request came from a Claude sandbox with restricted network access, which is not allowed to make this request. Send it from outside the sandbox, or from a sandbox with unrestricted network access.

#### Example

```bash
curl https://api.anthropic.com/v1/organizations/external_keys \
    -H 'Content-Type: application/json' \
    -H 'anthropic-version: 2026-10-21' \
    -H "Authorization: Bearer $ANTHROPIC_API_KEY" \
    -d '{
          "provider_config": {
            "kms_arn": "arn:aws:kms:us-east-1:111122223333:key/abcd1234-5678-90ab-cdef-000011112222",
            "type": "aws"
          },
          "user_profile_id": "uprof_01SDCCSbTxrXDpWc1phhtcfK"
        }'
```

##### Response (200)

```json
{
  "id": "ekey_01SDCCSbTxrXDpWc1phhtcfK",
  "attachment": {
    "type": "attached"
  },
  "created_at": "2024-10-30T23:58:27.427722Z",
  "display_name": "prod-us-key",
  "geo": "us",
  "provider_config": {
    "kms_arn": "arn:aws:kms:us-east-1:111122223333:key/abcd1234-5678-90ab-cdef-000011112222",
    "type": "aws",
    "region": "us-east-1",
    "role_arn": "arn:aws:iam::111122223333:role/anthropic-cmek"
  },
  "type": "external_key",
  "updated_at": "2024-10-30T23:58:27.427722Z",
  "user_profile_id": "uprof_01SDCCSbTxrXDpWc1phhtcfK"
}
```

#### Example (Claude Platform on AWS)

```bash
curl https://aws-external-anthropic.$AWS_REGION.api.aws/v1/organizations/external_keys \
    -H 'Content-Type: application/json' \
    -H 'anthropic-version: 2026-10-21' \
    --aws-sigv4 "aws:amz:$AWS_REGION:aws-external-anthropic" \
    --user "$AWS_ACCESS_KEY_ID:$AWS_SECRET_ACCESS_KEY" \
    -H "x-amz-security-token: $AWS_SESSION_TOKEN" \
    -H "anthropic-workspace-id: $ANTHROPIC_AWS_WORKSPACE_ID" \
    -d '{
          "provider_config": {
            "kms_arn": "arn:aws:kms:us-east-1:111122223333:key/abcd1234-5678-90ab-cdef-000011112222",
            "type": "aws"
          },
          "user_profile_id": "uprof_01SDCCSbTxrXDpWc1phhtcfK"
        }'
```

#### Example (Google Cloud, Anthropic managed)

```bash
curl https://claude.googleapis.com/v1/projects/$ANTHROPIC_GOOGLE_CLOUD_PROJECT/locations/global/claudeOrganization/invoke/v1/organizations/external_keys \
    -H 'Content-Type: application/json' \
    -H 'anthropic-version: 2026-10-21' \
    -H "Authorization: Bearer $(gcloud auth application-default print-access-token)" \
    -d '{
          "provider_config": {
            "kms_arn": "arn:aws:kms:us-east-1:111122223333:key/abcd1234-5678-90ab-cdef-000011112222",
            "type": "aws"
          },
          "user_profile_id": "uprof_01SDCCSbTxrXDpWc1phhtcfK"
        }'
```

### List External Keys

**GET** `/v1/organizations/external_keys`

List external key configs in the caller's organization.

Results are ordered by creation time (newest first). Use the
`next_page` cursor from the response to fetch subsequent pages.

#### Query parameters

- `limit: optional number`

  Number of results per page.

  default: 20, minimum: 1, maximum: 100

- `page: optional string`

  Opaque cursor from a previous response's `next_page`.

#### Headers

- `"anthropic-version": optional string`

  The version of the Claude API you want to use.

  Read more about versioning and our version history [here](https://platform.claude.com/docs/en/api/versioning?sdk=http).

#### Returns

- `data: array of BetaExternalKey`

  - `type: "external_key"`

    default: external_key

  - `id: string`

    Identifier of the external key config: a tagged ID prefixed `ekey_`, or, on Claude Platform on AWS, an AWS KMS key's ARN.

  - `attachment: BetaExternalKeyAttachedAttachment or BetaExternalKeyUnattachedAttachment`

    Whether any workspace uses this config to encrypt its data — counting live and archived workspaces (an archived workspace's data remains encrypted under the config), excluding deleted ones. Only an attached config is used by the encryption path; an `unattached` config is inert and can be deleted.

    - `BetaExternalKeyAttachedAttachment object`

      - `type: "attached"`

        default: attached

    - `BetaExternalKeyUnattachedAttachment object`

      - `type: "unattached"`

        default: unattached

  - `created_at: string`

    format: date-time

  - `display_name: string or null`

    Human-friendly display name. Null if none was set.

  - `geo: string`

    Data residency geo. Selects the region this key is used in.

  - `provider_config: BetaAWSExternalKeyConfig or BetaGCPExternalKeyConfig or BetaAzureExternalKeyConfig`

    KMS provider identity and auth coordinates.

    - `BetaAWSExternalKeyConfig object`

      - `type: "aws"`

      - `kms_arn: string`

        Full ARN of the AWS KMS key. On Claude Platform on AWS, alias ARNs are rejected, and your organization's own key must be a single-Region key.

        maxLength: 2048

      - `region: optional string or null`

        AWS region. Derived from `kms_arn` if omitted.

      - `role_arn: optional string or null`

        **Deprecated**: Leave this field out.

        IAM role ARN. This field is ignored.

    - `BetaGCPExternalKeyConfig object`

      - `type: "gcp"`

      - `key_name: string`

        Full resource name of the Cloud KMS key.

    - `BetaAzureExternalKeyConfig object`

      - `type: "azure"`

      - `key_name: string`

        Name of the key within the vault.

      - `tenant_id: string`

        Azure AD tenant ID.

      - `vault_uri: string`

        Key Vault data-plane URI — `https://{vault-name}.vault.azure.net` or `https://{hsm-name}.managedhsm.azure.net`.

      - `client_id: optional string or null`

        Azure AD application (client) ID. Omit to use Anthropic's multitenant app. Provide only if using a single-tenant app registration in the customer's directory.

  - `updated_at: string`

    format: date-time

  - `user_profile_id: string or null`

    ID of the user profile the key is bound to, or null if the key is not bound to one. A key bound to a user profile can only be attached to a Workspace that has the same user profile. A key that isn't bound can only be attached to a Workspace that has no user profile.

- `next_page: string or null`

  Opaque cursor for the next page, or null if no more results. Pass as `?page=` to fetch the next page.

#### Example

```bash
curl https://api.anthropic.com/v1/organizations/external_keys \
    -H 'anthropic-version: 2026-10-21' \
    -H "Authorization: Bearer $ANTHROPIC_API_KEY"
```

##### Response (200)

```json
{
  "data": [
    {
      "id": "ekey_01SDCCSbTxrXDpWc1phhtcfK",
      "attachment": {
        "type": "attached"
      },
      "created_at": "2024-10-30T23:58:27.427722Z",
      "display_name": "prod-us-key",
      "geo": "us",
      "provider_config": {
        "kms_arn": "arn:aws:kms:us-east-1:111122223333:key/abcd1234-5678-90ab-cdef-000011112222",
        "type": "aws",
        "region": "us-east-1",
        "role_arn": "arn:aws:iam::111122223333:role/anthropic-cmek"
      },
      "type": "external_key",
      "updated_at": "2024-10-30T23:58:27.427722Z",
      "user_profile_id": "uprof_01SDCCSbTxrXDpWc1phhtcfK"
    }
  ],
  "next_page": "next_page"
}
```

#### Example (Claude Platform on AWS)

```bash
curl https://aws-external-anthropic.$AWS_REGION.api.aws/v1/organizations/external_keys \
    -H 'anthropic-version: 2026-10-21' \
    --aws-sigv4 "aws:amz:$AWS_REGION:aws-external-anthropic" \
    --user "$AWS_ACCESS_KEY_ID:$AWS_SECRET_ACCESS_KEY" \
    -H "x-amz-security-token: $AWS_SESSION_TOKEN" \
    -H "anthropic-workspace-id: $ANTHROPIC_AWS_WORKSPACE_ID"
```

#### Example (Google Cloud, Anthropic managed)

```bash
curl https://claude.googleapis.com/v1/projects/$ANTHROPIC_GOOGLE_CLOUD_PROJECT/locations/global/claudeOrganization/invoke/v1/organizations/external_keys \
    -H 'anthropic-version: 2026-10-21' \
    -H "Authorization: Bearer $(gcloud auth application-default print-access-token)"
```

### Get External Key

**GET** `/v1/organizations/external_keys/{external_key_id}`

Retrieve a single external key config in the caller's organization by ID.

#### Path parameters

- `external_key_id: string`

  ID of the External Key.

  maxLength: 2048

#### Headers

- `"anthropic-version": optional string`

  The version of the Claude API you want to use.

  Read more about versioning and our version history [here](https://platform.claude.com/docs/en/api/versioning?sdk=http).

#### Returns

- `BetaExternalKey object`

  CMEK external key config belonging to the caller's organization.

  Configs are organization-scoped. Workspaces attach to a config; once any
  workspace references it, the provider fields become effectively immutable
  (existing encrypted data needs the config for decrypt).

  - `type: "external_key"`

    default: external_key

  - `id: string`

    Identifier of the external key config: a tagged ID prefixed `ekey_`, or, on Claude Platform on AWS, an AWS KMS key's ARN.

  - `attachment: BetaExternalKeyAttachedAttachment or BetaExternalKeyUnattachedAttachment`

    Whether any workspace uses this config to encrypt its data — counting live and archived workspaces (an archived workspace's data remains encrypted under the config), excluding deleted ones. Only an attached config is used by the encryption path; an `unattached` config is inert and can be deleted.

    - `BetaExternalKeyAttachedAttachment object`

      - `type: "attached"`

        default: attached

    - `BetaExternalKeyUnattachedAttachment object`

      - `type: "unattached"`

        default: unattached

  - `created_at: string`

    format: date-time

  - `display_name: string or null`

    Human-friendly display name. Null if none was set.

  - `geo: string`

    Data residency geo. Selects the region this key is used in.

  - `provider_config: BetaAWSExternalKeyConfig or BetaGCPExternalKeyConfig or BetaAzureExternalKeyConfig`

    KMS provider identity and auth coordinates.

    - `BetaAWSExternalKeyConfig object`

      - `type: "aws"`

      - `kms_arn: string`

        Full ARN of the AWS KMS key. On Claude Platform on AWS, alias ARNs are rejected, and your organization's own key must be a single-Region key.

        maxLength: 2048

      - `region: optional string or null`

        AWS region. Derived from `kms_arn` if omitted.

      - `role_arn: optional string or null`

        **Deprecated**: Leave this field out.

        IAM role ARN. This field is ignored.

    - `BetaGCPExternalKeyConfig object`

      - `type: "gcp"`

      - `key_name: string`

        Full resource name of the Cloud KMS key.

    - `BetaAzureExternalKeyConfig object`

      - `type: "azure"`

      - `key_name: string`

        Name of the key within the vault.

      - `tenant_id: string`

        Azure AD tenant ID.

      - `vault_uri: string`

        Key Vault data-plane URI — `https://{vault-name}.vault.azure.net` or `https://{hsm-name}.managedhsm.azure.net`.

      - `client_id: optional string or null`

        Azure AD application (client) ID. Omit to use Anthropic's multitenant app. Provide only if using a single-tenant app registration in the customer's directory.

  - `updated_at: string`

    format: date-time

  - `user_profile_id: string or null`

    ID of the user profile the key is bound to, or null if the key is not bound to one. A key bound to a user profile can only be attached to a Workspace that has the same user profile. A key that isn't bound can only be attached to a Workspace that has no user profile.

#### Example

```bash
curl https://api.anthropic.com/v1/organizations/external_keys/$EXTERNAL_KEY_ID \
    -H 'anthropic-version: 2026-10-21' \
    -H "Authorization: Bearer $ANTHROPIC_API_KEY"
```

##### Response (200)

```json
{
  "id": "ekey_01SDCCSbTxrXDpWc1phhtcfK",
  "attachment": {
    "type": "attached"
  },
  "created_at": "2024-10-30T23:58:27.427722Z",
  "display_name": "prod-us-key",
  "geo": "us",
  "provider_config": {
    "kms_arn": "arn:aws:kms:us-east-1:111122223333:key/abcd1234-5678-90ab-cdef-000011112222",
    "type": "aws",
    "region": "us-east-1",
    "role_arn": "arn:aws:iam::111122223333:role/anthropic-cmek"
  },
  "type": "external_key",
  "updated_at": "2024-10-30T23:58:27.427722Z",
  "user_profile_id": "uprof_01SDCCSbTxrXDpWc1phhtcfK"
}
```

#### Example (Claude Platform on AWS)

```bash
curl https://aws-external-anthropic.$AWS_REGION.api.aws/v1/organizations/external_keys/$EXTERNAL_KEY_ID \
    -H 'anthropic-version: 2026-10-21' \
    --aws-sigv4 "aws:amz:$AWS_REGION:aws-external-anthropic" \
    --user "$AWS_ACCESS_KEY_ID:$AWS_SECRET_ACCESS_KEY" \
    -H "x-amz-security-token: $AWS_SESSION_TOKEN" \
    -H "anthropic-workspace-id: $ANTHROPIC_AWS_WORKSPACE_ID"
```

#### Example (Google Cloud, Anthropic managed)

```bash
curl https://claude.googleapis.com/v1/projects/$ANTHROPIC_GOOGLE_CLOUD_PROJECT/locations/global/claudeOrganization/invoke/v1/organizations/external_keys/$EXTERNAL_KEY_ID \
    -H 'anthropic-version: 2026-10-21' \
    -H "Authorization: Bearer $(gcloud auth application-default print-access-token)"
```

### Update External Key

**POST** `/v1/organizations/external_keys/{external_key_id}`

Partially update an external key config. Omitted fields are left unchanged.

`display_name` is always editable. `geo` and `provider_config` cannot
be changed once any workspace references this config, and a Google Cloud
key's provider and `key_name` cannot be changed at all.

#### Path parameters

- `external_key_id: string`

  ID of the External Key.

  maxLength: 2048

#### Headers

- `"anthropic-version": optional string`

  The version of the Claude API you want to use.

  Read more about versioning and our version history [here](https://platform.claude.com/docs/en/api/versioning?sdk=http).

#### Body parameters

- `display_name: optional string or null`

  Human-friendly display name.

  minLength: 1, maxLength: 255

- `geo: optional "us" or null`

  Data residency geo. Only `us` is supported.

- `provider_config: optional BetaAWSExternalKeyConfig or BetaGCPExternalKeyConfig or BetaAzureExternalKeyConfigParam or null`

  KMS provider identity and auth coordinates.

  - `BetaAWSExternalKeyConfig object`

    - `type: "aws"`

    - `kms_arn: string`

      Full ARN of the AWS KMS key. On Claude Platform on AWS, alias ARNs are rejected, and your organization's own key must be a single-Region key.

      maxLength: 2048

    - `region: optional string or null`

      AWS region. Derived from `kms_arn` if omitted.

    - `role_arn: optional string or null`

      **Deprecated**: Leave this field out.

      IAM role ARN. This field is ignored.

  - `BetaGCPExternalKeyConfig object`

    - `type: "gcp"`

    - `key_name: string`

      Full resource name of the Cloud KMS key.

  - `BetaAzureExternalKeyConfigParam object`

    Azure Key Vault provider configuration.

    - `type: "azure"`

    - `key_name: string`

      Name of the key within the vault.

    - `tenant_id: string`

      Azure AD tenant ID.

    - `vault_uri: string`

      Key Vault data-plane URI — `https://{vault-name}.vault.azure.net` or `https://{hsm-name}.managedhsm.azure.net`.

    - `client_id: optional string or null`

      Azure AD application (client) ID. Omit to use Anthropic's multitenant app. Provide only if using a single-tenant app registration in the customer's directory.

#### Returns

- `BetaExternalKey object`

  CMEK external key config belonging to the caller's organization.

  Configs are organization-scoped. Workspaces attach to a config; once any
  workspace references it, the provider fields become effectively immutable
  (existing encrypted data needs the config for decrypt).

  - `type: "external_key"`

    default: external_key

  - `id: string`

    Identifier of the external key config: a tagged ID prefixed `ekey_`, or, on Claude Platform on AWS, an AWS KMS key's ARN.

  - `attachment: BetaExternalKeyAttachedAttachment or BetaExternalKeyUnattachedAttachment`

    Whether any workspace uses this config to encrypt its data — counting live and archived workspaces (an archived workspace's data remains encrypted under the config), excluding deleted ones. Only an attached config is used by the encryption path; an `unattached` config is inert and can be deleted.

    - `BetaExternalKeyAttachedAttachment object`

      - `type: "attached"`

        default: attached

    - `BetaExternalKeyUnattachedAttachment object`

      - `type: "unattached"`

        default: unattached

  - `created_at: string`

    format: date-time

  - `display_name: string or null`

    Human-friendly display name. Null if none was set.

  - `geo: string`

    Data residency geo. Selects the region this key is used in.

  - `provider_config: BetaAWSExternalKeyConfig or BetaGCPExternalKeyConfig or BetaAzureExternalKeyConfig`

    KMS provider identity and auth coordinates.

    - `BetaAWSExternalKeyConfig object`

      - `type: "aws"`

      - `kms_arn: string`

        Full ARN of the AWS KMS key. On Claude Platform on AWS, alias ARNs are rejected, and your organization's own key must be a single-Region key.

        maxLength: 2048

      - `region: optional string or null`

        AWS region. Derived from `kms_arn` if omitted.

      - `role_arn: optional string or null`

        **Deprecated**: Leave this field out.

        IAM role ARN. This field is ignored.

    - `BetaGCPExternalKeyConfig object`

      - `type: "gcp"`

      - `key_name: string`

        Full resource name of the Cloud KMS key.

    - `BetaAzureExternalKeyConfig object`

      - `type: "azure"`

      - `key_name: string`

        Name of the key within the vault.

      - `tenant_id: string`

        Azure AD tenant ID.

      - `vault_uri: string`

        Key Vault data-plane URI — `https://{vault-name}.vault.azure.net` or `https://{hsm-name}.managedhsm.azure.net`.

      - `client_id: optional string or null`

        Azure AD application (client) ID. Omit to use Anthropic's multitenant app. Provide only if using a single-tenant app registration in the customer's directory.

  - `updated_at: string`

    format: date-time

  - `user_profile_id: string or null`

    ID of the user profile the key is bound to, or null if the key is not bound to one. A key bound to a user profile can only be attached to a Workspace that has the same user profile. A key that isn't bound can only be attached to a Workspace that has no user profile.

#### Errors

Any method can also return the general [HTTP errors](https://platform.claude.com/docs/en/api/errors?sdk=http).

Each code below is the value of `error.details.error_code` in the response body.

- `external_key_in_workspace_policy` (HTTP status 400)

  The External Key can't be deleted or reconfigured while the organization's Workspace Policy lists it as an allowed key.

- `sandbox_egress_restricted` (HTTP status 403)

  The request came from a Claude sandbox with restricted network access, which is not allowed to make this request. Send it from outside the sandbox, or from a sandbox with unrestricted network access.

#### Example

```bash
curl https://api.anthropic.com/v1/organizations/external_keys/$EXTERNAL_KEY_ID \
    -H 'Content-Type: application/json' \
    -H 'anthropic-version: 2026-10-21' \
    -H "Authorization: Bearer $ANTHROPIC_API_KEY" \
    -d '{}'
```

##### Response (200)

```json
{
  "id": "ekey_01SDCCSbTxrXDpWc1phhtcfK",
  "attachment": {
    "type": "attached"
  },
  "created_at": "2024-10-30T23:58:27.427722Z",
  "display_name": "prod-us-key",
  "geo": "us",
  "provider_config": {
    "kms_arn": "arn:aws:kms:us-east-1:111122223333:key/abcd1234-5678-90ab-cdef-000011112222",
    "type": "aws",
    "region": "us-east-1",
    "role_arn": "arn:aws:iam::111122223333:role/anthropic-cmek"
  },
  "type": "external_key",
  "updated_at": "2024-10-30T23:58:27.427722Z",
  "user_profile_id": "uprof_01SDCCSbTxrXDpWc1phhtcfK"
}
```

#### Example (Claude Platform on AWS)

```bash
curl https://aws-external-anthropic.$AWS_REGION.api.aws/v1/organizations/external_keys/$EXTERNAL_KEY_ID \
    -H 'Content-Type: application/json' \
    -H 'anthropic-version: 2026-10-21' \
    --aws-sigv4 "aws:amz:$AWS_REGION:aws-external-anthropic" \
    --user "$AWS_ACCESS_KEY_ID:$AWS_SECRET_ACCESS_KEY" \
    -H "x-amz-security-token: $AWS_SESSION_TOKEN" \
    -H "anthropic-workspace-id: $ANTHROPIC_AWS_WORKSPACE_ID" \
    -d '{}'
```

#### Example (Google Cloud, Anthropic managed)

```bash
curl https://claude.googleapis.com/v1/projects/$ANTHROPIC_GOOGLE_CLOUD_PROJECT/locations/global/claudeOrganization/invoke/v1/organizations/external_keys/$EXTERNAL_KEY_ID \
    -H 'Content-Type: application/json' \
    -H 'anthropic-version: 2026-10-21' \
    -H "Authorization: Bearer $(gcloud auth application-default print-access-token)" \
    -d '{}'
```

### Delete External Key

**DELETE** `/v1/organizations/external_keys/{external_key_id}`

Delete an external key config.

The request is rejected if any workspace still references this config.

#### Path parameters

- `external_key_id: string`

  ID of the External Key.

  maxLength: 2048

#### Headers

- `"anthropic-version": optional string`

  The version of the Claude API you want to use.

  Read more about versioning and our version history [here](https://platform.claude.com/docs/en/api/versioning?sdk=http).

#### Returns

- `type: "external_key_deleted"`

  default: external_key_deleted

- `external_key_id: string`

  ID of the deleted External Key.

- `id: string`

  **Deprecated**: Use `external_key_id` instead; `id` always has the same value.

  ID of the deleted External Key.

#### Errors

Any method can also return the general [HTTP errors](https://platform.claude.com/docs/en/api/errors?sdk=http).

Each code below is the value of `error.details.error_code` in the response body.

- `external_key_in_workspace_policy` (HTTP status 400)

  The External Key can't be deleted or reconfigured while the organization's Workspace Policy lists it as an allowed key.

- `sandbox_egress_restricted` (HTTP status 403)

  The request came from a Claude sandbox with restricted network access, which is not allowed to make this request. Send it from outside the sandbox, or from a sandbox with unrestricted network access.

#### Example

```bash
curl https://api.anthropic.com/v1/organizations/external_keys/$EXTERNAL_KEY_ID \
    -X DELETE \
    -H 'anthropic-version: 2026-10-21' \
    -H "Authorization: Bearer $ANTHROPIC_API_KEY"
```

##### Response (200)

```json
{
  "id": "ekey_01AbCdEfGhIjKlMnOpQrStUv",
  "external_key_id": "ekey_01AbCdEfGhIjKlMnOpQrStUv",
  "type": "external_key_deleted"
}
```

#### Example (Claude Platform on AWS)

```bash
curl https://aws-external-anthropic.$AWS_REGION.api.aws/v1/organizations/external_keys/$EXTERNAL_KEY_ID \
    -X DELETE \
    -H 'anthropic-version: 2026-10-21' \
    --aws-sigv4 "aws:amz:$AWS_REGION:aws-external-anthropic" \
    --user "$AWS_ACCESS_KEY_ID:$AWS_SECRET_ACCESS_KEY" \
    -H "x-amz-security-token: $AWS_SESSION_TOKEN" \
    -H "anthropic-workspace-id: $ANTHROPIC_AWS_WORKSPACE_ID"
```

#### Example (Google Cloud, Anthropic managed)

```bash
curl https://claude.googleapis.com/v1/projects/$ANTHROPIC_GOOGLE_CLOUD_PROJECT/locations/global/claudeOrganization/invoke/v1/organizations/external_keys/$EXTERNAL_KEY_ID \
    -X DELETE \
    -H 'anthropic-version: 2026-10-21' \
    -H "Authorization: Bearer $(gcloud auth application-default print-access-token)"
```

### Validate External Key

**POST** `/v1/organizations/external_keys/{external_key_id}/validate`

Validate an external key config against the customer's KMS.

Anthropic performs an encrypt/decrypt roundtrip against the configured
KMS key and waits up to 30 seconds for the result. The response status is
`success` if the roundtrip succeeded, or `failure` with an error
message if it failed or timed out.

#### Path parameters

- `external_key_id: string`

  ID of the External Key.

  maxLength: 2048

#### Headers

- `"anthropic-version": optional string`

  The version of the Claude API you want to use.

  Read more about versioning and our version history [here](https://platform.claude.com/docs/en/api/versioning?sdk=http).

#### Returns

- `type: "external_key_validation"`

  default: external_key_validation

- `error: string or null`

  Error message when status is `failure`. Null otherwise.

- `status: "failure" or "success"`

  `success` — encrypt/decrypt roundtrip succeeded. `failure` — the roundtrip failed or timed out; see `error`.

  - `"failure"`

  - `"success"`

#### Errors

Any method can also return the general [HTTP errors](https://platform.claude.com/docs/en/api/errors?sdk=http).

Each code below is the value of `error.details.error_code` in the response body.

- `sandbox_egress_restricted` (HTTP status 403)

  The request came from a Claude sandbox with restricted network access, which is not allowed to make this request. Send it from outside the sandbox, or from a sandbox with unrestricted network access.

#### Example

```bash
curl https://api.anthropic.com/v1/organizations/external_keys/$EXTERNAL_KEY_ID/validate \
    -X POST \
    -H 'Content-Length: 0' \
    -H 'anthropic-version: 2026-10-21' \
    -H "Authorization: Bearer $ANTHROPIC_API_KEY"
```

##### Response (200)

```json
{
  "error": "error",
  "status": "failure",
  "type": "external_key_validation"
}
```

#### Example (Google Cloud, Anthropic managed)

```bash
curl https://claude.googleapis.com/v1/projects/$ANTHROPIC_GOOGLE_CLOUD_PROJECT/locations/global/claudeOrganization/invoke/v1/organizations/external_keys/$EXTERNAL_KEY_ID/validate \
    -X POST \
    -H 'Content-Length: 0' \
    -H 'anthropic-version: 2026-10-21' \
    -H "Authorization: Bearer $(gcloud auth application-default print-access-token)"
```

## Organization › Federation › Issuers

### Create Federation Issuer

**POST** `/v1/organizations/federation_issuers`

**Requires an OAuth access token with the `org:admin` scope**, from `ant auth login --scope org:admin` or a workload identity federation rule; Admin API keys are not accepted. See [Manage WIF with the Admin API](https://platform.claude.com/docs/en/manage-claude/wif-admin-api?sdk=http).

Register an OIDC issuer that Anthropic will trust for workload identity
federation in your organization.

The `jwks` field controls how the issuer's signing keys are obtained and
takes one of three shapes selected by `type`: `discovery` (resolve keys
through OIDC discovery), `explicit_url` (fetch keys from a fixed JWKS
URL), or `inline` (provide a static key set). When `jwks.type` is
`discovery` and no `discovery_base` is set, the issuer URL must be
publicly reachable over HTTPS so Anthropic can fetch the discovery
document; for `explicit_url` and `inline` modes the issuer URL is only
matched as the JWT's `iss` claim and is not fetched.

#### Headers

- `"anthropic-version": optional string`

  The version of the Claude API you want to use.

  Read more about versioning and our version history [here](https://platform.claude.com/docs/en/api/versioning?sdk=http).

- `"anthropic-beta": optional array of AnthropicBeta`

  Optional header to specify the beta version(s) you want to use.

  - `string`

  - `"computer-use-2024-10-22"`

  - `"computer-use-2025-01-24"`

  - `"output-128k-2025-02-19"`

  - `"mcp-client-2025-04-04"`

  - `"mcp-client-2025-11-20"`

  - `"dev-full-thinking-2025-05-14"`

  - `"interleaved-thinking-2025-05-14"`

  - `"code-execution-2025-05-22"`

  - `"context-1m-2025-08-07"`

  - `"context-management-2025-06-27"`

  - `"model-context-window-exceeded-2025-08-26"`

  - `"fast-mode-2026-02-01"`

  - `"output-300k-2026-03-24"`

  - `"user-profiles-2026-03-24"`

  - `"user-profiles-2026-08-18"`

  - `"user-profiles-2026-09-04"`

  - `"advisor-tool-2026-03-01"`

  - `"managed-agents-2026-04-01"`

  - `"dreaming-2026-04-21"`

  - `"thinking-token-count-2026-05-13"`

  - `"server-side-fallback-2026-06-01"`

  - `"server-side-fallback-2026-07-01"`

  - `"fallback-credit-2026-06-01"`

  - `"fallback-credit-2026-07-01"`

  - `"agent-memory-2026-07-22"`

  - `"mid-conversation-tool-changes-2026-07-01"`

  - `"compact-2026-01-12"`

  - `"computer-use-2025-11-24"`

  - `"mcp-tunnels-2026-06-22"`

  - `"structured-outputs-2025-11-13"`

  - `"task-budgets-2026-03-13"`

  - `"thinking-display-updates-2026-08-18"`

  - `"mid-conversation-output-config-2026-07-01"`

  - `"thinking-binding-controls-2026-08-01"`

  - `"mid-conversation-system-clear-at-2026-08-21"`

  - `"compact-2026-09-04"`

  - `"inline-tools-2026-09-15"`

  - `"mcp-client-2026-09-15"`

  - `"ce-plugins-2026-09-01"`

  - `"spend-limit-reads-2026-09-26"`

  - `"telemetry-destinations-2026-08-11"`

  - `"webhooks-2026-10-07"`

  - `"admin-user-sign-out-2026-10-08"`

  - `"message-threads-2026-08-12"`

  - `"analytics-usage-cost-2026-08-24"`

  - `"experimental-claude-tag-2026-10-21"`

  - `"admin-ip-allowlist-2026-10-22"`

  - `"ce-claude-code-managed-settings-2026-10-06"`

  - `"ce-connectors-2026-09-16"`

  - `"ce-project-tags-2026-10-09"`

  - `"efs-2026-10-01"`

  - `"google-managed-data-controls-2026-09-01"`

  - `"mcp-client-2026-11-21"`

  - `"platform-efs-attestation-2026-11-05"`

  - `"resumption-2026-10-08"`

  - `"thinking-display-titles-2026-12-01"`

  - `"user-profiles-billing-2026-10-01"`

#### Body parameters

- `issuer_url: string`

  The `iss` claim value to match against.

  minLength: 1

- `name: string`

  Slug identifier (lowercase, digits, hyphens). Unique within the organization; a duplicate name returns 409.

  minLength: 1, maxLength: 255

- `check_jti: optional boolean or null`

  Whether the jwt-bearer exchange enforces JTI single-use (replay protection) for tokens from this issuer. Defaults to true. Applies only to assertions carrying a `jti` claim; tokens without one are accepted without single-use enforcement.

- `jwks: optional BetaJWKSDiscovery or BetaJWKSExplicitURL or BetaJWKSInline`

  How signing keys are obtained. Defaults to OIDC discovery.

  - `BetaJWKSDiscovery object`

    JWKS via the issuer's OIDC discovery document.

    - `type: "discovery"`

    - `ca_cert_pem: optional string or null`

      Optional custom CA (PEM) for TLS verification of the JWKS fetch.

      maxLength: 8192

    - `discovery_base: optional string or null`

      Set when the discovery URL differs from `issuer_url`.

  - `BetaJWKSExplicitURL object`

    JWKS fetched from a fixed endpoint.

    - `type: "explicit_url"`

    - `url: string`

      JWKS endpoint.

      minLength: 1

    - `ca_cert_pem: optional string or null`

      Optional custom CA (PEM) for TLS verification of the JWKS fetch.

      maxLength: 8192

  - `BetaJWKSInline object`

    JWKS supplied directly; no network fetch.

    - `type: "inline"`

    - `keys: array of map[unknown]`

      Inline JWK objects.

      minItems: 1

- `max_jwt_lifetime_seconds: optional number or null`

  Maximum allowed iat→exp spread for assertions from this issuer (1-176400 seconds, i.e. up to 49h). Defaults to 3600 (1h). Assertions must carry both `iat` and `exp`; a missing `iat` is rejected.

  minimum: 1, maximum: 176400

#### Returns

- `BetaFederationIssuer object`

  Registered external OIDC identity provider.

  Records an external IdP the organization trusts for the RFC 7523
  jwt-bearer grant. The `issuer_url` must match the JWT `iss` claim exactly.

  - `type: "federation_issuer"`

    default: federation_issuer

  - `id: string`

    Tagged ID of the federation issuer.

  - `archived_at: string or null`

    If set, all rules referencing this issuer reject token exchange.

    format: date-time

  - `archived_by_actor_id: string or null`

    Tagged ID (`user_`/`svac_`) of the actor that archived this issuer.

  - `check_jti: boolean`

    Whether the jwt-bearer exchange enforces JTI single-use (replay protection) for tokens from this issuer. Applies only to assertions carrying a `jti` claim; tokens without one are accepted without single-use enforcement.

  - `created_at: string`

    When this issuer was created.

    format: date-time

  - `created_by_actor_id: string or null`

    Tagged ID (`user_`/`svac_`) of the actor that created this issuer.

  - `issuer_url: string`

    The `iss` claim value. Incoming JWTs must match exactly.

  - `jwks: BetaJWKSDiscovery or BetaJWKSExplicitURL or BetaJWKSInline`

    How signing keys are obtained for signature verification.

    - `BetaJWKSDiscovery object`

      JWKS via the issuer's OIDC discovery document.

      - `type: "discovery"`

      - `ca_cert_pem: optional string or null`

        Optional custom CA (PEM) for TLS verification of the JWKS fetch.

        maxLength: 8192

      - `discovery_base: optional string or null`

        Set when the discovery URL differs from `issuer_url`.

    - `BetaJWKSExplicitURL object`

      JWKS fetched from a fixed endpoint.

      - `type: "explicit_url"`

      - `url: string`

        JWKS endpoint.

        minLength: 1

      - `ca_cert_pem: optional string or null`

        Optional custom CA (PEM) for TLS verification of the JWKS fetch.

        maxLength: 8192

    - `BetaJWKSInline object`

      JWKS supplied directly; no network fetch.

      - `type: "inline"`

      - `keys: array of map[unknown]`

        Inline JWK objects.

        minItems: 1

  - `jwks_polling_disabled_at: string or null`

    If set, Anthropic's JWKS poller has paused polling for this issuer after repeated fetch failures. Re-enable by sending `jwks_polling_disabled: false` via the issuer update endpoint (POST) once the upstream JWKS endpoint is fixed. You may need a Console session for this if the issuer backs a rule with any scope other than `workspace:developer` or `workspace:inference`. See [Permissions and constraints](https://platform.claude.com/docs/en/manage-claude/wif-admin-api?sdk=http#permissions-and-constraints).

    format: date-time

  - `max_jwt_lifetime_seconds: number`

    Maximum allowed iat→exp spread for assertions from this issuer (1-176400 seconds, i.e. up to 49h). Assertions must carry both `iat` and `exp`; a missing `iat` is rejected.

  - `name: string`

    Admin-chosen slug identifier.

  - `poll_status: BetaFederationIssuerPollStatus or null`

    Live state of Anthropic's JWKS polling for this issuer. Populated on both single-issuer retrieval and list responses, including archived issuers. Typically null for inline-key issuers (no polling), or when poll status is temporarily unavailable or polling has not started yet.

    - `consecutive_failures: number`

      Consecutive fetch failures since the last success.

    - `last_fetched_at: string or null`

      When the last successful fetch completed.

      format: date-time

    - `next_poll_at: string or null`

      When the next fetch is scheduled. Null if paused.

      format: date-time

  - `updated_at: string`

    When this issuer was last updated.

    format: date-time

  - `updated_by_actor_id: string or null`

    Tagged ID (`user_`/`svac_`) of the actor that last updated this issuer.

#### Errors

Any method can also return the general [HTTP errors](https://platform.claude.com/docs/en/api/errors?sdk=http).

Each code below is the value of `error.details.error_code` in the response body.

- `sandbox_egress_restricted` (HTTP status 403)

  The request came from a Claude sandbox with restricted network access, which is not allowed to make this request. Send it from outside the sandbox, or from a sandbox with unrestricted network access.

#### Example

```bash
curl https://api.anthropic.com/v1/organizations/federation_issuers \
    -H 'Content-Type: application/json' \
    -H 'anthropic-version: 2026-10-21' \
    -H "Authorization: Bearer $ANTHROPIC_API_KEY" \
    -d '{
          "issuer_url": "https://token.actions.githubusercontent.com",
          "name": "github-actions"
        }'
```

##### Response (200)

```json
{
  "id": "fdis_01SDCCSbTxrXDpWc1phhtcfK",
  "archived_at": "2019-12-27T18:11:19.117Z",
  "archived_by_actor_id": "archived_by_actor_id",
  "check_jti": true,
  "created_at": "2024-10-30T23:58:27.427722Z",
  "created_by_actor_id": "created_by_actor_id",
  "issuer_url": "https://token.actions.githubusercontent.com",
  "jwks": {
    "type": "discovery",
    "ca_cert_pem": "ca_cert_pem",
    "discovery_base": "discovery_base"
  },
  "jwks_polling_disabled_at": "2019-12-27T18:11:19.117Z",
  "max_jwt_lifetime_seconds": 0,
  "name": "github-actions",
  "poll_status": {
    "consecutive_failures": 0,
    "last_fetched_at": "2019-12-27T18:11:19.117Z",
    "next_poll_at": "2019-12-27T18:11:19.117Z"
  },
  "type": "federation_issuer",
  "updated_at": "2024-10-30T23:58:27.427722Z",
  "updated_by_actor_id": "updated_by_actor_id"
}
```

### List Federation Issuers

**GET** `/v1/organizations/federation_issuers`

**Requires an OAuth access token with the `org:admin` scope**, from `ant auth login --scope org:admin` or a workload identity federation rule; Admin API keys are not accepted. See [Manage WIF with the Admin API](https://platform.claude.com/docs/en/manage-claude/wif-admin-api?sdk=http).

List federation issuers in your organization.

Archived issuers are excluded unless `include_archived=true`.

#### Query parameters

- `include_archived: optional boolean`

  Include archived resources. Defaults to false.

  default: false

- `limit: optional number`

  Number of results per page.

  default: 20, minimum: 1, maximum: 100

- `page: optional string`

  Opaque cursor from a previous response's `next_page`.

#### Headers

- `"anthropic-version": optional string`

  The version of the Claude API you want to use.

  Read more about versioning and our version history [here](https://platform.claude.com/docs/en/api/versioning?sdk=http).

- `"anthropic-beta": optional array of AnthropicBeta`

  Optional header to specify the beta version(s) you want to use.

  - `string`

  - `"computer-use-2024-10-22"`

  - `"computer-use-2025-01-24"`

  - `"output-128k-2025-02-19"`

  - `"mcp-client-2025-04-04"`

  - `"mcp-client-2025-11-20"`

  - `"dev-full-thinking-2025-05-14"`

  - `"interleaved-thinking-2025-05-14"`

  - `"code-execution-2025-05-22"`

  - `"context-1m-2025-08-07"`

  - `"context-management-2025-06-27"`

  - `"model-context-window-exceeded-2025-08-26"`

  - `"fast-mode-2026-02-01"`

  - `"output-300k-2026-03-24"`

  - `"user-profiles-2026-03-24"`

  - `"user-profiles-2026-08-18"`

  - `"user-profiles-2026-09-04"`

  - `"advisor-tool-2026-03-01"`

  - `"managed-agents-2026-04-01"`

  - `"dreaming-2026-04-21"`

  - `"thinking-token-count-2026-05-13"`

  - `"server-side-fallback-2026-06-01"`

  - `"server-side-fallback-2026-07-01"`

  - `"fallback-credit-2026-06-01"`

  - `"fallback-credit-2026-07-01"`

  - `"agent-memory-2026-07-22"`

  - `"mid-conversation-tool-changes-2026-07-01"`

  - `"compact-2026-01-12"`

  - `"computer-use-2025-11-24"`

  - `"mcp-tunnels-2026-06-22"`

  - `"structured-outputs-2025-11-13"`

  - `"task-budgets-2026-03-13"`

  - `"thinking-display-updates-2026-08-18"`

  - `"mid-conversation-output-config-2026-07-01"`

  - `"thinking-binding-controls-2026-08-01"`

  - `"mid-conversation-system-clear-at-2026-08-21"`

  - `"compact-2026-09-04"`

  - `"inline-tools-2026-09-15"`

  - `"mcp-client-2026-09-15"`

  - `"ce-plugins-2026-09-01"`

  - `"spend-limit-reads-2026-09-26"`

  - `"telemetry-destinations-2026-08-11"`

  - `"webhooks-2026-10-07"`

  - `"admin-user-sign-out-2026-10-08"`

  - `"message-threads-2026-08-12"`

  - `"analytics-usage-cost-2026-08-24"`

  - `"experimental-claude-tag-2026-10-21"`

  - `"admin-ip-allowlist-2026-10-22"`

  - `"ce-claude-code-managed-settings-2026-10-06"`

  - `"ce-connectors-2026-09-16"`

  - `"ce-project-tags-2026-10-09"`

  - `"efs-2026-10-01"`

  - `"google-managed-data-controls-2026-09-01"`

  - `"mcp-client-2026-11-21"`

  - `"platform-efs-attestation-2026-11-05"`

  - `"resumption-2026-10-08"`

  - `"thinking-display-titles-2026-12-01"`

  - `"user-profiles-billing-2026-10-01"`

#### Returns

- `data: array of BetaFederationIssuer`

  - `type: "federation_issuer"`

    default: federation_issuer

  - `id: string`

    Tagged ID of the federation issuer.

  - `archived_at: string or null`

    If set, all rules referencing this issuer reject token exchange.

    format: date-time

  - `archived_by_actor_id: string or null`

    Tagged ID (`user_`/`svac_`) of the actor that archived this issuer.

  - `check_jti: boolean`

    Whether the jwt-bearer exchange enforces JTI single-use (replay protection) for tokens from this issuer. Applies only to assertions carrying a `jti` claim; tokens without one are accepted without single-use enforcement.

  - `created_at: string`

    When this issuer was created.

    format: date-time

  - `created_by_actor_id: string or null`

    Tagged ID (`user_`/`svac_`) of the actor that created this issuer.

  - `issuer_url: string`

    The `iss` claim value. Incoming JWTs must match exactly.

  - `jwks: BetaJWKSDiscovery or BetaJWKSExplicitURL or BetaJWKSInline`

    How signing keys are obtained for signature verification.

    - `BetaJWKSDiscovery object`

      JWKS via the issuer's OIDC discovery document.

      - `type: "discovery"`

      - `ca_cert_pem: optional string or null`

        Optional custom CA (PEM) for TLS verification of the JWKS fetch.

        maxLength: 8192

      - `discovery_base: optional string or null`

        Set when the discovery URL differs from `issuer_url`.

    - `BetaJWKSExplicitURL object`

      JWKS fetched from a fixed endpoint.

      - `type: "explicit_url"`

      - `url: string`

        JWKS endpoint.

        minLength: 1

      - `ca_cert_pem: optional string or null`

        Optional custom CA (PEM) for TLS verification of the JWKS fetch.

        maxLength: 8192

    - `BetaJWKSInline object`

      JWKS supplied directly; no network fetch.

      - `type: "inline"`

      - `keys: array of map[unknown]`

        Inline JWK objects.

        minItems: 1

  - `jwks_polling_disabled_at: string or null`

    If set, Anthropic's JWKS poller has paused polling for this issuer after repeated fetch failures. Re-enable by sending `jwks_polling_disabled: false` via the issuer update endpoint (POST) once the upstream JWKS endpoint is fixed. You may need a Console session for this if the issuer backs a rule with any scope other than `workspace:developer` or `workspace:inference`. See [Permissions and constraints](https://platform.claude.com/docs/en/manage-claude/wif-admin-api?sdk=http#permissions-and-constraints).

    format: date-time

  - `max_jwt_lifetime_seconds: number`

    Maximum allowed iat→exp spread for assertions from this issuer (1-176400 seconds, i.e. up to 49h). Assertions must carry both `iat` and `exp`; a missing `iat` is rejected.

  - `name: string`

    Admin-chosen slug identifier.

  - `poll_status: BetaFederationIssuerPollStatus or null`

    Live state of Anthropic's JWKS polling for this issuer. Populated on both single-issuer retrieval and list responses, including archived issuers. Typically null for inline-key issuers (no polling), or when poll status is temporarily unavailable or polling has not started yet.

    - `consecutive_failures: number`

      Consecutive fetch failures since the last success.

    - `last_fetched_at: string or null`

      When the last successful fetch completed.

      format: date-time

    - `next_poll_at: string or null`

      When the next fetch is scheduled. Null if paused.

      format: date-time

  - `updated_at: string`

    When this issuer was last updated.

    format: date-time

  - `updated_by_actor_id: string or null`

    Tagged ID (`user_`/`svac_`) of the actor that last updated this issuer.

- `next_page: string or null`

  Opaque cursor for the next page, or null if no more results.

#### Example

```bash
curl https://api.anthropic.com/v1/organizations/federation_issuers \
    -H 'anthropic-version: 2026-10-21' \
    -H "Authorization: Bearer $ANTHROPIC_API_KEY"
```

##### Response (200)

```json
{
  "data": [
    {
      "id": "fdis_01SDCCSbTxrXDpWc1phhtcfK",
      "archived_at": "2019-12-27T18:11:19.117Z",
      "archived_by_actor_id": "archived_by_actor_id",
      "check_jti": true,
      "created_at": "2024-10-30T23:58:27.427722Z",
      "created_by_actor_id": "created_by_actor_id",
      "issuer_url": "https://token.actions.githubusercontent.com",
      "jwks": {
        "type": "discovery",
        "ca_cert_pem": "ca_cert_pem",
        "discovery_base": "discovery_base"
      },
      "jwks_polling_disabled_at": "2019-12-27T18:11:19.117Z",
      "max_jwt_lifetime_seconds": 0,
      "name": "github-actions",
      "poll_status": {
        "consecutive_failures": 0,
        "last_fetched_at": "2019-12-27T18:11:19.117Z",
        "next_poll_at": "2019-12-27T18:11:19.117Z"
      },
      "type": "federation_issuer",
      "updated_at": "2024-10-30T23:58:27.427722Z",
      "updated_by_actor_id": "updated_by_actor_id"
    }
  ],
  "next_page": "next_page"
}
```

### Get Federation Issuer

**GET** `/v1/organizations/federation_issuers/{federation_issuer_id}`

**Requires an OAuth access token with the `org:admin` scope**, from `ant auth login --scope org:admin` or a workload identity federation rule; Admin API keys are not accepted. See [Manage WIF with the Admin API](https://platform.claude.com/docs/en/manage-claude/wif-admin-api?sdk=http).

Retrieve a federation issuer by its ID (`fdis_...`).

#### Path parameters

- `federation_issuer_id: string`

  ID of the federation issuer.

#### Headers

- `"anthropic-version": optional string`

  The version of the Claude API you want to use.

  Read more about versioning and our version history [here](https://platform.claude.com/docs/en/api/versioning?sdk=http).

- `"anthropic-beta": optional array of AnthropicBeta`

  Optional header to specify the beta version(s) you want to use.

  - `string`

  - `"computer-use-2024-10-22"`

  - `"computer-use-2025-01-24"`

  - `"output-128k-2025-02-19"`

  - `"mcp-client-2025-04-04"`

  - `"mcp-client-2025-11-20"`

  - `"dev-full-thinking-2025-05-14"`

  - `"interleaved-thinking-2025-05-14"`

  - `"code-execution-2025-05-22"`

  - `"context-1m-2025-08-07"`

  - `"context-management-2025-06-27"`

  - `"model-context-window-exceeded-2025-08-26"`

  - `"fast-mode-2026-02-01"`

  - `"output-300k-2026-03-24"`

  - `"user-profiles-2026-03-24"`

  - `"user-profiles-2026-08-18"`

  - `"user-profiles-2026-09-04"`

  - `"advisor-tool-2026-03-01"`

  - `"managed-agents-2026-04-01"`

  - `"dreaming-2026-04-21"`

  - `"thinking-token-count-2026-05-13"`

  - `"server-side-fallback-2026-06-01"`

  - `"server-side-fallback-2026-07-01"`

  - `"fallback-credit-2026-06-01"`

  - `"fallback-credit-2026-07-01"`

  - `"agent-memory-2026-07-22"`

  - `"mid-conversation-tool-changes-2026-07-01"`

  - `"compact-2026-01-12"`

  - `"computer-use-2025-11-24"`

  - `"mcp-tunnels-2026-06-22"`

  - `"structured-outputs-2025-11-13"`

  - `"task-budgets-2026-03-13"`

  - `"thinking-display-updates-2026-08-18"`

  - `"mid-conversation-output-config-2026-07-01"`

  - `"thinking-binding-controls-2026-08-01"`

  - `"mid-conversation-system-clear-at-2026-08-21"`

  - `"compact-2026-09-04"`

  - `"inline-tools-2026-09-15"`

  - `"mcp-client-2026-09-15"`

  - `"ce-plugins-2026-09-01"`

  - `"spend-limit-reads-2026-09-26"`

  - `"telemetry-destinations-2026-08-11"`

  - `"webhooks-2026-10-07"`

  - `"admin-user-sign-out-2026-10-08"`

  - `"message-threads-2026-08-12"`

  - `"analytics-usage-cost-2026-08-24"`

  - `"experimental-claude-tag-2026-10-21"`

  - `"admin-ip-allowlist-2026-10-22"`

  - `"ce-claude-code-managed-settings-2026-10-06"`

  - `"ce-connectors-2026-09-16"`

  - `"ce-project-tags-2026-10-09"`

  - `"efs-2026-10-01"`

  - `"google-managed-data-controls-2026-09-01"`

  - `"mcp-client-2026-11-21"`

  - `"platform-efs-attestation-2026-11-05"`

  - `"resumption-2026-10-08"`

  - `"thinking-display-titles-2026-12-01"`

  - `"user-profiles-billing-2026-10-01"`

#### Returns

- `BetaFederationIssuer object`

  Registered external OIDC identity provider.

  Records an external IdP the organization trusts for the RFC 7523
  jwt-bearer grant. The `issuer_url` must match the JWT `iss` claim exactly.

  - `type: "federation_issuer"`

    default: federation_issuer

  - `id: string`

    Tagged ID of the federation issuer.

  - `archived_at: string or null`

    If set, all rules referencing this issuer reject token exchange.

    format: date-time

  - `archived_by_actor_id: string or null`

    Tagged ID (`user_`/`svac_`) of the actor that archived this issuer.

  - `check_jti: boolean`

    Whether the jwt-bearer exchange enforces JTI single-use (replay protection) for tokens from this issuer. Applies only to assertions carrying a `jti` claim; tokens without one are accepted without single-use enforcement.

  - `created_at: string`

    When this issuer was created.

    format: date-time

  - `created_by_actor_id: string or null`

    Tagged ID (`user_`/`svac_`) of the actor that created this issuer.

  - `issuer_url: string`

    The `iss` claim value. Incoming JWTs must match exactly.

  - `jwks: BetaJWKSDiscovery or BetaJWKSExplicitURL or BetaJWKSInline`

    How signing keys are obtained for signature verification.

    - `BetaJWKSDiscovery object`

      JWKS via the issuer's OIDC discovery document.

      - `type: "discovery"`

      - `ca_cert_pem: optional string or null`

        Optional custom CA (PEM) for TLS verification of the JWKS fetch.

        maxLength: 8192

      - `discovery_base: optional string or null`

        Set when the discovery URL differs from `issuer_url`.

    - `BetaJWKSExplicitURL object`

      JWKS fetched from a fixed endpoint.

      - `type: "explicit_url"`

      - `url: string`

        JWKS endpoint.

        minLength: 1

      - `ca_cert_pem: optional string or null`

        Optional custom CA (PEM) for TLS verification of the JWKS fetch.

        maxLength: 8192

    - `BetaJWKSInline object`

      JWKS supplied directly; no network fetch.

      - `type: "inline"`

      - `keys: array of map[unknown]`

        Inline JWK objects.

        minItems: 1

  - `jwks_polling_disabled_at: string or null`

    If set, Anthropic's JWKS poller has paused polling for this issuer after repeated fetch failures. Re-enable by sending `jwks_polling_disabled: false` via the issuer update endpoint (POST) once the upstream JWKS endpoint is fixed. You may need a Console session for this if the issuer backs a rule with any scope other than `workspace:developer` or `workspace:inference`. See [Permissions and constraints](https://platform.claude.com/docs/en/manage-claude/wif-admin-api?sdk=http#permissions-and-constraints).

    format: date-time

  - `max_jwt_lifetime_seconds: number`

    Maximum allowed iat→exp spread for assertions from this issuer (1-176400 seconds, i.e. up to 49h). Assertions must carry both `iat` and `exp`; a missing `iat` is rejected.

  - `name: string`

    Admin-chosen slug identifier.

  - `poll_status: BetaFederationIssuerPollStatus or null`

    Live state of Anthropic's JWKS polling for this issuer. Populated on both single-issuer retrieval and list responses, including archived issuers. Typically null for inline-key issuers (no polling), or when poll status is temporarily unavailable or polling has not started yet.

    - `consecutive_failures: number`

      Consecutive fetch failures since the last success.

    - `last_fetched_at: string or null`

      When the last successful fetch completed.

      format: date-time

    - `next_poll_at: string or null`

      When the next fetch is scheduled. Null if paused.

      format: date-time

  - `updated_at: string`

    When this issuer was last updated.

    format: date-time

  - `updated_by_actor_id: string or null`

    Tagged ID (`user_`/`svac_`) of the actor that last updated this issuer.

#### Example

```bash
curl https://api.anthropic.com/v1/organizations/federation_issuers/$FEDERATION_ISSUER_ID \
    -H 'anthropic-version: 2026-10-21' \
    -H "Authorization: Bearer $ANTHROPIC_API_KEY"
```

##### Response (200)

```json
{
  "id": "fdis_01SDCCSbTxrXDpWc1phhtcfK",
  "archived_at": "2019-12-27T18:11:19.117Z",
  "archived_by_actor_id": "archived_by_actor_id",
  "check_jti": true,
  "created_at": "2024-10-30T23:58:27.427722Z",
  "created_by_actor_id": "created_by_actor_id",
  "issuer_url": "https://token.actions.githubusercontent.com",
  "jwks": {
    "type": "discovery",
    "ca_cert_pem": "ca_cert_pem",
    "discovery_base": "discovery_base"
  },
  "jwks_polling_disabled_at": "2019-12-27T18:11:19.117Z",
  "max_jwt_lifetime_seconds": 0,
  "name": "github-actions",
  "poll_status": {
    "consecutive_failures": 0,
    "last_fetched_at": "2019-12-27T18:11:19.117Z",
    "next_poll_at": "2019-12-27T18:11:19.117Z"
  },
  "type": "federation_issuer",
  "updated_at": "2024-10-30T23:58:27.427722Z",
  "updated_by_actor_id": "updated_by_actor_id"
}
```

### Update Federation Issuer

**POST** `/v1/organizations/federation_issuers/{federation_issuer_id}`

**Requires an OAuth access token with the `org:admin` scope**, from `ant auth login --scope org:admin` or a workload identity federation rule; Admin API keys are not accepted. See [Manage WIF with the Admin API](https://platform.claude.com/docs/en/manage-claude/wif-admin-api?sdk=http).

Partially update a federation issuer.

Setting `jwks` replaces the full JWKS shape at once. Archived issuers
cannot be updated; this returns 400. Create a new issuer instead.

To update an issuer that backs a rule with a scope other than
`workspace:developer` or `workspace:inference`, you may need a Console
session. See [Permissions and
constraints](https://platform.claude.com/docs/en/manage-claude/wif-admin-api?sdk=http#permissions-and-constraints).

#### Path parameters

- `federation_issuer_id: string`

  ID of the federation issuer to update.

#### Headers

- `"anthropic-version": optional string`

  The version of the Claude API you want to use.

  Read more about versioning and our version history [here](https://platform.claude.com/docs/en/api/versioning?sdk=http).

- `"anthropic-beta": optional array of AnthropicBeta`

  Optional header to specify the beta version(s) you want to use.

  - `string`

  - `"computer-use-2024-10-22"`

  - `"computer-use-2025-01-24"`

  - `"output-128k-2025-02-19"`

  - `"mcp-client-2025-04-04"`

  - `"mcp-client-2025-11-20"`

  - `"dev-full-thinking-2025-05-14"`

  - `"interleaved-thinking-2025-05-14"`

  - `"code-execution-2025-05-22"`

  - `"context-1m-2025-08-07"`

  - `"context-management-2025-06-27"`

  - `"model-context-window-exceeded-2025-08-26"`

  - `"fast-mode-2026-02-01"`

  - `"output-300k-2026-03-24"`

  - `"user-profiles-2026-03-24"`

  - `"user-profiles-2026-08-18"`

  - `"user-profiles-2026-09-04"`

  - `"advisor-tool-2026-03-01"`

  - `"managed-agents-2026-04-01"`

  - `"dreaming-2026-04-21"`

  - `"thinking-token-count-2026-05-13"`

  - `"server-side-fallback-2026-06-01"`

  - `"server-side-fallback-2026-07-01"`

  - `"fallback-credit-2026-06-01"`

  - `"fallback-credit-2026-07-01"`

  - `"agent-memory-2026-07-22"`

  - `"mid-conversation-tool-changes-2026-07-01"`

  - `"compact-2026-01-12"`

  - `"computer-use-2025-11-24"`

  - `"mcp-tunnels-2026-06-22"`

  - `"structured-outputs-2025-11-13"`

  - `"task-budgets-2026-03-13"`

  - `"thinking-display-updates-2026-08-18"`

  - `"mid-conversation-output-config-2026-07-01"`

  - `"thinking-binding-controls-2026-08-01"`

  - `"mid-conversation-system-clear-at-2026-08-21"`

  - `"compact-2026-09-04"`

  - `"inline-tools-2026-09-15"`

  - `"mcp-client-2026-09-15"`

  - `"ce-plugins-2026-09-01"`

  - `"spend-limit-reads-2026-09-26"`

  - `"telemetry-destinations-2026-08-11"`

  - `"webhooks-2026-10-07"`

  - `"admin-user-sign-out-2026-10-08"`

  - `"message-threads-2026-08-12"`

  - `"analytics-usage-cost-2026-08-24"`

  - `"experimental-claude-tag-2026-10-21"`

  - `"admin-ip-allowlist-2026-10-22"`

  - `"ce-claude-code-managed-settings-2026-10-06"`

  - `"ce-connectors-2026-09-16"`

  - `"ce-project-tags-2026-10-09"`

  - `"efs-2026-10-01"`

  - `"google-managed-data-controls-2026-09-01"`

  - `"mcp-client-2026-11-21"`

  - `"platform-efs-attestation-2026-11-05"`

  - `"resumption-2026-10-08"`

  - `"thinking-display-titles-2026-12-01"`

  - `"user-profiles-billing-2026-10-01"`

#### Body parameters

- `check_jti: optional boolean or null`

  Whether the jwt-bearer exchange enforces JTI single-use (replay protection) for tokens from this issuer. Applies only to assertions carrying a `jti` claim; tokens without one are accepted without single-use enforcement.

- `issuer_url: optional string or null`

  Replaces the `iss` claim value to match against. For discovery-mode issuers without a `discovery_base`, this is also the URL Anthropic fetches the OIDC discovery document and signing keys from, so changing it repoints the JWKS source. Changing the issuer URL to a well-known shared platform is rejected while any live rule under this issuer would not constrain tenant identity.

  minLength: 1

- `jwks: optional BetaJWKSDiscovery or BetaJWKSExplicitURL or BetaJWKSInline or null`

  Replaces the entire JWKS configuration.

  - `BetaJWKSDiscovery object`

    JWKS via the issuer's OIDC discovery document.

    - `type: "discovery"`

    - `ca_cert_pem: optional string or null`

      Optional custom CA (PEM) for TLS verification of the JWKS fetch.

      maxLength: 8192

    - `discovery_base: optional string or null`

      Set when the discovery URL differs from `issuer_url`.

  - `BetaJWKSExplicitURL object`

    JWKS fetched from a fixed endpoint.

    - `type: "explicit_url"`

    - `url: string`

      JWKS endpoint.

      minLength: 1

    - `ca_cert_pem: optional string or null`

      Optional custom CA (PEM) for TLS verification of the JWKS fetch.

      maxLength: 8192

  - `BetaJWKSInline object`

    JWKS supplied directly; no network fetch.

    - `type: "inline"`

    - `keys: array of map[unknown]`

      Inline JWK objects.

      minItems: 1

- `jwks_polling_disabled: optional boolean or null`

  Only `false` is accepted, to re-enable polling after the system pauses it. Polling is paused automatically; sending `true` is rejected.

- `max_jwt_lifetime_seconds: optional number or null`

  Maximum allowed iat→exp spread for assertions from this issuer (1-176400 seconds, i.e. up to 49h). Assertions must carry both `iat` and `exp`; a missing `iat` is rejected.

  minimum: 1, maximum: 176400

- `name: optional string or null`

  Replaces the slug identifier (lowercase, digits, hyphens). Unique within the organization; a duplicate name returns 409.

  minLength: 1, maxLength: 255

#### Returns

- `BetaFederationIssuer object`

  Registered external OIDC identity provider.

  Records an external IdP the organization trusts for the RFC 7523
  jwt-bearer grant. The `issuer_url` must match the JWT `iss` claim exactly.

  - `type: "federation_issuer"`

    default: federation_issuer

  - `id: string`

    Tagged ID of the federation issuer.

  - `archived_at: string or null`

    If set, all rules referencing this issuer reject token exchange.

    format: date-time

  - `archived_by_actor_id: string or null`

    Tagged ID (`user_`/`svac_`) of the actor that archived this issuer.

  - `check_jti: boolean`

    Whether the jwt-bearer exchange enforces JTI single-use (replay protection) for tokens from this issuer. Applies only to assertions carrying a `jti` claim; tokens without one are accepted without single-use enforcement.

  - `created_at: string`

    When this issuer was created.

    format: date-time

  - `created_by_actor_id: string or null`

    Tagged ID (`user_`/`svac_`) of the actor that created this issuer.

  - `issuer_url: string`

    The `iss` claim value. Incoming JWTs must match exactly.

  - `jwks: BetaJWKSDiscovery or BetaJWKSExplicitURL or BetaJWKSInline`

    How signing keys are obtained for signature verification.

    - `BetaJWKSDiscovery object`

      JWKS via the issuer's OIDC discovery document.

      - `type: "discovery"`

      - `ca_cert_pem: optional string or null`

        Optional custom CA (PEM) for TLS verification of the JWKS fetch.

        maxLength: 8192

      - `discovery_base: optional string or null`

        Set when the discovery URL differs from `issuer_url`.

    - `BetaJWKSExplicitURL object`

      JWKS fetched from a fixed endpoint.

      - `type: "explicit_url"`

      - `url: string`

        JWKS endpoint.

        minLength: 1

      - `ca_cert_pem: optional string or null`

        Optional custom CA (PEM) for TLS verification of the JWKS fetch.

        maxLength: 8192

    - `BetaJWKSInline object`

      JWKS supplied directly; no network fetch.

      - `type: "inline"`

      - `keys: array of map[unknown]`

        Inline JWK objects.

        minItems: 1

  - `jwks_polling_disabled_at: string or null`

    If set, Anthropic's JWKS poller has paused polling for this issuer after repeated fetch failures. Re-enable by sending `jwks_polling_disabled: false` via the issuer update endpoint (POST) once the upstream JWKS endpoint is fixed. You may need a Console session for this if the issuer backs a rule with any scope other than `workspace:developer` or `workspace:inference`. See [Permissions and constraints](https://platform.claude.com/docs/en/manage-claude/wif-admin-api?sdk=http#permissions-and-constraints).

    format: date-time

  - `max_jwt_lifetime_seconds: number`

    Maximum allowed iat→exp spread for assertions from this issuer (1-176400 seconds, i.e. up to 49h). Assertions must carry both `iat` and `exp`; a missing `iat` is rejected.

  - `name: string`

    Admin-chosen slug identifier.

  - `poll_status: BetaFederationIssuerPollStatus or null`

    Live state of Anthropic's JWKS polling for this issuer. Populated on both single-issuer retrieval and list responses, including archived issuers. Typically null for inline-key issuers (no polling), or when poll status is temporarily unavailable or polling has not started yet.

    - `consecutive_failures: number`

      Consecutive fetch failures since the last success.

    - `last_fetched_at: string or null`

      When the last successful fetch completed.

      format: date-time

    - `next_poll_at: string or null`

      When the next fetch is scheduled. Null if paused.

      format: date-time

  - `updated_at: string`

    When this issuer was last updated.

    format: date-time

  - `updated_by_actor_id: string or null`

    Tagged ID (`user_`/`svac_`) of the actor that last updated this issuer.

#### Errors

Any method can also return the general [HTTP errors](https://platform.claude.com/docs/en/api/errors?sdk=http).

Each code below is the value of `error.details.error_code` in the response body.

- `sandbox_egress_restricted` (HTTP status 403)

  The request came from a Claude sandbox with restricted network access, which is not allowed to make this request. Send it from outside the sandbox, or from a sandbox with unrestricted network access.

#### Example

```bash
curl https://api.anthropic.com/v1/organizations/federation_issuers/$FEDERATION_ISSUER_ID \
    -H 'Content-Type: application/json' \
    -H 'anthropic-version: 2026-10-21' \
    -H "Authorization: Bearer $ANTHROPIC_API_KEY" \
    -d '{}'
```

##### Response (200)

```json
{
  "id": "fdis_01SDCCSbTxrXDpWc1phhtcfK",
  "archived_at": "2019-12-27T18:11:19.117Z",
  "archived_by_actor_id": "archived_by_actor_id",
  "check_jti": true,
  "created_at": "2024-10-30T23:58:27.427722Z",
  "created_by_actor_id": "created_by_actor_id",
  "issuer_url": "https://token.actions.githubusercontent.com",
  "jwks": {
    "type": "discovery",
    "ca_cert_pem": "ca_cert_pem",
    "discovery_base": "discovery_base"
  },
  "jwks_polling_disabled_at": "2019-12-27T18:11:19.117Z",
  "max_jwt_lifetime_seconds": 0,
  "name": "github-actions",
  "poll_status": {
    "consecutive_failures": 0,
    "last_fetched_at": "2019-12-27T18:11:19.117Z",
    "next_poll_at": "2019-12-27T18:11:19.117Z"
  },
  "type": "federation_issuer",
  "updated_at": "2024-10-30T23:58:27.427722Z",
  "updated_by_actor_id": "updated_by_actor_id"
}
```

### Archive Federation Issuer

**POST** `/v1/organizations/federation_issuers/{federation_issuer_id}/archive`

**Requires an OAuth access token with the `org:admin` scope**, from `ant auth login --scope org:admin` or a workload identity federation rule; Admin API keys are not accepted. See [Manage WIF with the Admin API](https://platform.claude.com/docs/en/manage-claude/wif-admin-api?sdk=http).

Archive a federation issuer.

Idempotent; re-archiving returns the issuer with its original
`archived_at`. Rejected with 400 if any live (non-archived) federation
rule still references the issuer; archive those rules first (a rule's
issuer cannot be changed), or recreate them against another issuer.

#### Path parameters

- `federation_issuer_id: string`

  ID of the federation issuer to archive.

#### Headers

- `"anthropic-version": optional string`

  The version of the Claude API you want to use.

  Read more about versioning and our version history [here](https://platform.claude.com/docs/en/api/versioning?sdk=http).

- `"anthropic-beta": optional array of AnthropicBeta`

  Optional header to specify the beta version(s) you want to use.

  - `string`

  - `"computer-use-2024-10-22"`

  - `"computer-use-2025-01-24"`

  - `"output-128k-2025-02-19"`

  - `"mcp-client-2025-04-04"`

  - `"mcp-client-2025-11-20"`

  - `"dev-full-thinking-2025-05-14"`

  - `"interleaved-thinking-2025-05-14"`

  - `"code-execution-2025-05-22"`

  - `"context-1m-2025-08-07"`

  - `"context-management-2025-06-27"`

  - `"model-context-window-exceeded-2025-08-26"`

  - `"fast-mode-2026-02-01"`

  - `"output-300k-2026-03-24"`

  - `"user-profiles-2026-03-24"`

  - `"user-profiles-2026-08-18"`

  - `"user-profiles-2026-09-04"`

  - `"advisor-tool-2026-03-01"`

  - `"managed-agents-2026-04-01"`

  - `"dreaming-2026-04-21"`

  - `"thinking-token-count-2026-05-13"`

  - `"server-side-fallback-2026-06-01"`

  - `"server-side-fallback-2026-07-01"`

  - `"fallback-credit-2026-06-01"`

  - `"fallback-credit-2026-07-01"`

  - `"agent-memory-2026-07-22"`

  - `"mid-conversation-tool-changes-2026-07-01"`

  - `"compact-2026-01-12"`

  - `"computer-use-2025-11-24"`

  - `"mcp-tunnels-2026-06-22"`

  - `"structured-outputs-2025-11-13"`

  - `"task-budgets-2026-03-13"`

  - `"thinking-display-updates-2026-08-18"`

  - `"mid-conversation-output-config-2026-07-01"`

  - `"thinking-binding-controls-2026-08-01"`

  - `"mid-conversation-system-clear-at-2026-08-21"`

  - `"compact-2026-09-04"`

  - `"inline-tools-2026-09-15"`

  - `"mcp-client-2026-09-15"`

  - `"ce-plugins-2026-09-01"`

  - `"spend-limit-reads-2026-09-26"`

  - `"telemetry-destinations-2026-08-11"`

  - `"webhooks-2026-10-07"`

  - `"admin-user-sign-out-2026-10-08"`

  - `"message-threads-2026-08-12"`

  - `"analytics-usage-cost-2026-08-24"`

  - `"experimental-claude-tag-2026-10-21"`

  - `"admin-ip-allowlist-2026-10-22"`

  - `"ce-claude-code-managed-settings-2026-10-06"`

  - `"ce-connectors-2026-09-16"`

  - `"ce-project-tags-2026-10-09"`

  - `"efs-2026-10-01"`

  - `"google-managed-data-controls-2026-09-01"`

  - `"mcp-client-2026-11-21"`

  - `"platform-efs-attestation-2026-11-05"`

  - `"resumption-2026-10-08"`

  - `"thinking-display-titles-2026-12-01"`

  - `"user-profiles-billing-2026-10-01"`

#### Returns

- `BetaFederationIssuer object`

  Registered external OIDC identity provider.

  Records an external IdP the organization trusts for the RFC 7523
  jwt-bearer grant. The `issuer_url` must match the JWT `iss` claim exactly.

  - `type: "federation_issuer"`

    default: federation_issuer

  - `id: string`

    Tagged ID of the federation issuer.

  - `archived_at: string or null`

    If set, all rules referencing this issuer reject token exchange.

    format: date-time

  - `archived_by_actor_id: string or null`

    Tagged ID (`user_`/`svac_`) of the actor that archived this issuer.

  - `check_jti: boolean`

    Whether the jwt-bearer exchange enforces JTI single-use (replay protection) for tokens from this issuer. Applies only to assertions carrying a `jti` claim; tokens without one are accepted without single-use enforcement.

  - `created_at: string`

    When this issuer was created.

    format: date-time

  - `created_by_actor_id: string or null`

    Tagged ID (`user_`/`svac_`) of the actor that created this issuer.

  - `issuer_url: string`

    The `iss` claim value. Incoming JWTs must match exactly.

  - `jwks: BetaJWKSDiscovery or BetaJWKSExplicitURL or BetaJWKSInline`

    How signing keys are obtained for signature verification.

    - `BetaJWKSDiscovery object`

      JWKS via the issuer's OIDC discovery document.

      - `type: "discovery"`

      - `ca_cert_pem: optional string or null`

        Optional custom CA (PEM) for TLS verification of the JWKS fetch.

        maxLength: 8192

      - `discovery_base: optional string or null`

        Set when the discovery URL differs from `issuer_url`.

    - `BetaJWKSExplicitURL object`

      JWKS fetched from a fixed endpoint.

      - `type: "explicit_url"`

      - `url: string`

        JWKS endpoint.

        minLength: 1

      - `ca_cert_pem: optional string or null`

        Optional custom CA (PEM) for TLS verification of the JWKS fetch.

        maxLength: 8192

    - `BetaJWKSInline object`

      JWKS supplied directly; no network fetch.

      - `type: "inline"`

      - `keys: array of map[unknown]`

        Inline JWK objects.

        minItems: 1

  - `jwks_polling_disabled_at: string or null`

    If set, Anthropic's JWKS poller has paused polling for this issuer after repeated fetch failures. Re-enable by sending `jwks_polling_disabled: false` via the issuer update endpoint (POST) once the upstream JWKS endpoint is fixed. You may need a Console session for this if the issuer backs a rule with any scope other than `workspace:developer` or `workspace:inference`. See [Permissions and constraints](https://platform.claude.com/docs/en/manage-claude/wif-admin-api?sdk=http#permissions-and-constraints).

    format: date-time

  - `max_jwt_lifetime_seconds: number`

    Maximum allowed iat→exp spread for assertions from this issuer (1-176400 seconds, i.e. up to 49h). Assertions must carry both `iat` and `exp`; a missing `iat` is rejected.

  - `name: string`

    Admin-chosen slug identifier.

  - `poll_status: BetaFederationIssuerPollStatus or null`

    Live state of Anthropic's JWKS polling for this issuer. Populated on both single-issuer retrieval and list responses, including archived issuers. Typically null for inline-key issuers (no polling), or when poll status is temporarily unavailable or polling has not started yet.

    - `consecutive_failures: number`

      Consecutive fetch failures since the last success.

    - `last_fetched_at: string or null`

      When the last successful fetch completed.

      format: date-time

    - `next_poll_at: string or null`

      When the next fetch is scheduled. Null if paused.

      format: date-time

  - `updated_at: string`

    When this issuer was last updated.

    format: date-time

  - `updated_by_actor_id: string or null`

    Tagged ID (`user_`/`svac_`) of the actor that last updated this issuer.

#### Errors

Any method can also return the general [HTTP errors](https://platform.claude.com/docs/en/api/errors?sdk=http).

Each code below is the value of `error.details.error_code` in the response body.

- `sandbox_egress_restricted` (HTTP status 403)

  The request came from a Claude sandbox with restricted network access, which is not allowed to make this request. Send it from outside the sandbox, or from a sandbox with unrestricted network access.

#### Example

```bash
curl https://api.anthropic.com/v1/organizations/federation_issuers/$FEDERATION_ISSUER_ID/archive \
    -X POST \
    -H 'Content-Length: 0' \
    -H 'anthropic-version: 2026-10-21' \
    -H "Authorization: Bearer $ANTHROPIC_API_KEY"
```

##### Response (200)

```json
{
  "id": "fdis_01SDCCSbTxrXDpWc1phhtcfK",
  "archived_at": "2019-12-27T18:11:19.117Z",
  "archived_by_actor_id": "archived_by_actor_id",
  "check_jti": true,
  "created_at": "2024-10-30T23:58:27.427722Z",
  "created_by_actor_id": "created_by_actor_id",
  "issuer_url": "https://token.actions.githubusercontent.com",
  "jwks": {
    "type": "discovery",
    "ca_cert_pem": "ca_cert_pem",
    "discovery_base": "discovery_base"
  },
  "jwks_polling_disabled_at": "2019-12-27T18:11:19.117Z",
  "max_jwt_lifetime_seconds": 0,
  "name": "github-actions",
  "poll_status": {
    "consecutive_failures": 0,
    "last_fetched_at": "2019-12-27T18:11:19.117Z",
    "next_poll_at": "2019-12-27T18:11:19.117Z"
  },
  "type": "federation_issuer",
  "updated_at": "2024-10-30T23:58:27.427722Z",
  "updated_by_actor_id": "updated_by_actor_id"
}
```

## Organization › Federation › Rules

### Create Federation Rule

**POST** `/v1/organizations/federation_rules`

**Requires an OAuth access token with the `org:admin` scope**, from `ant auth login --scope org:admin` or a workload identity federation rule; Admin API keys are not accepted. See [Manage WIF with the Admin API](https://platform.claude.com/docs/en/manage-claude/wif-admin-api?sdk=http).

Create a federation rule owned by your organization.

The referenced issuer and the target service account must already exist
in the same organization; invalid references are rejected with a 400
error. The workspace reference is validated. Membership is not checked
at rule creation: token exchange resolves a single enabled workspace per
call and is rejected unless the target service account is a member of
that workspace (it is implicitly a member of the default workspace).
Rules on well-known shared issuers (GitHub Actions, GitLab, Buildkite,
Terraform Cloud, Google) must constrain tenant identity via an
identity-bearing claim, a tenant-pinning subject prefix (such as
`repo:YOUR_ORG/...`), or a CEL condition referencing one of those
identity claims (e.g. `claims.repository_owner`). With an OAuth token, you can
manage rules whose `oauth_scope` is `workspace:developer` or
`workspace:inference`. For other scopes, you may need a Console session. See
[Permissions and
constraints](https://platform.claude.com/docs/en/manage-claude/wif-admin-api?sdk=http#permissions-and-constraints).

#### Headers

- `"anthropic-version": optional string`

  The version of the Claude API you want to use.

  Read more about versioning and our version history [here](https://platform.claude.com/docs/en/api/versioning?sdk=http).

- `"anthropic-beta": optional array of AnthropicBeta`

  Optional header to specify the beta version(s) you want to use.

  - `string`

  - `"computer-use-2024-10-22"`

  - `"computer-use-2025-01-24"`

  - `"output-128k-2025-02-19"`

  - `"mcp-client-2025-04-04"`

  - `"mcp-client-2025-11-20"`

  - `"dev-full-thinking-2025-05-14"`

  - `"interleaved-thinking-2025-05-14"`

  - `"code-execution-2025-05-22"`

  - `"context-1m-2025-08-07"`

  - `"context-management-2025-06-27"`

  - `"model-context-window-exceeded-2025-08-26"`

  - `"fast-mode-2026-02-01"`

  - `"output-300k-2026-03-24"`

  - `"user-profiles-2026-03-24"`

  - `"user-profiles-2026-08-18"`

  - `"user-profiles-2026-09-04"`

  - `"advisor-tool-2026-03-01"`

  - `"managed-agents-2026-04-01"`

  - `"dreaming-2026-04-21"`

  - `"thinking-token-count-2026-05-13"`

  - `"server-side-fallback-2026-06-01"`

  - `"server-side-fallback-2026-07-01"`

  - `"fallback-credit-2026-06-01"`

  - `"fallback-credit-2026-07-01"`

  - `"agent-memory-2026-07-22"`

  - `"mid-conversation-tool-changes-2026-07-01"`

  - `"compact-2026-01-12"`

  - `"computer-use-2025-11-24"`

  - `"mcp-tunnels-2026-06-22"`

  - `"structured-outputs-2025-11-13"`

  - `"task-budgets-2026-03-13"`

  - `"thinking-display-updates-2026-08-18"`

  - `"mid-conversation-output-config-2026-07-01"`

  - `"thinking-binding-controls-2026-08-01"`

  - `"mid-conversation-system-clear-at-2026-08-21"`

  - `"compact-2026-09-04"`

  - `"inline-tools-2026-09-15"`

  - `"mcp-client-2026-09-15"`

  - `"ce-plugins-2026-09-01"`

  - `"spend-limit-reads-2026-09-26"`

  - `"telemetry-destinations-2026-08-11"`

  - `"webhooks-2026-10-07"`

  - `"admin-user-sign-out-2026-10-08"`

  - `"message-threads-2026-08-12"`

  - `"analytics-usage-cost-2026-08-24"`

  - `"experimental-claude-tag-2026-10-21"`

  - `"admin-ip-allowlist-2026-10-22"`

  - `"ce-claude-code-managed-settings-2026-10-06"`

  - `"ce-connectors-2026-09-16"`

  - `"ce-project-tags-2026-10-09"`

  - `"efs-2026-10-01"`

  - `"google-managed-data-controls-2026-09-01"`

  - `"mcp-client-2026-11-21"`

  - `"platform-efs-attestation-2026-11-05"`

  - `"resumption-2026-10-08"`

  - `"thinking-display-titles-2026-12-01"`

  - `"user-profiles-billing-2026-10-01"`

#### Body parameters

- `issuer_id: string`

  Tagged ID of the federation issuer.

- `match: BetaFederationRuleMatch`

  Conditions the verified JWT must satisfy for this rule to apply. At least one of `subject_prefix` (other than a wildcard-only value like `*`), `claims`, or `condition` is required; `audience` alone is not sufficient, and neither is an `iss` entry in `claims` that equals the issuer's own `issuer_url`.

  - `audience: optional string or null`

    Exact match against the `aud` claim (any element if array). When omitted, the JWT's `aud` must still equal Anthropic's expected audience for the issuer; setting this field overrides that default.

    maxLength: 1024

  - `claims: optional map[string] or null`

    Exact-match `{claim: value}` pairs against top-level claims. Only string-valued claims can be matched; use `condition` for non-string claims.

  - `condition: optional string or null`

    CEL expression over claims for logic the structural fields can't express. Must evaluate to a boolean and may reference only the `claims` variable; a constant-true expression (such as `true`) is rejected with 400.

    maxLength: 4096

  - `subject_prefix: optional string or null`

    Match the verified JWT `sub` claim. Exact match unless the value ends with `*`, in which case it is a prefix match. Example: `repo:my-org/my-repo:ref:refs/heads/main`.

    maxLength: 1024

- `name: string`

  Slug identifier (lowercase, digits, hyphens). Unique within the organization; a duplicate name returns 409.

  minLength: 1, maxLength: 255

- `oauth_scope: string`

  Space-separated OAuth scopes. With an OAuth token, you can set `workspace:developer` or `workspace:inference`. To set other scopes, such as `org:admin`, you may need a Console session. See [Permissions and constraints](https://platform.claude.com/docs/en/manage-claude/wif-admin-api?sdk=http#permissions-and-constraints).

  minLength: 1

- `target: BetaServiceAccountTarget`

  Identity that tokens minted via this rule act as. Currently always a `service_account` target.

  - `type: "service_account"`

  - `service_account_id: string`

    Tagged ID of the service account to mint tokens for.

  - `service_account_name: optional string or null`

    Service account's display name at read time. Ignored on writes.

- `applies_to_all_workspaces: optional boolean`

  When true, enable this rule for every workspace in the org (including workspaces created later).

- `attributes: optional map[string] or null`

  CEL expressions `{name: expr}` extracting named values from claims. Not yet supported; any non-empty value is rejected with 400.

- `description: optional string or null`

  Optional free-text description.

  maxLength: 2000

- `token_lifetime_seconds: optional number`

  Lifetime in seconds for access tokens minted via this rule (60-86400). Defaults to 3600 (1h). Minted tokens are capped at `max(60, min(this value, 2 × remaining assertion validity))` seconds.

  minimum: 60, maximum: 86400

- `workspace_id: optional string or null`

  Tagged ID of the workspace to enable this rule for. Required unless `applies_to_all_workspaces` is true. Additional workspaces can be added via the `/federation_rules/{federation_rule_id}/workspaces` sub-resource.

#### Returns

- `BetaFederationRule object`

  Authorization rule binding an external OIDC identity to Anthropic.

  Evaluates the match conditions and mints an OAuth access token for the
  resolved target, scoped to a single workspace where the rule is enabled
  (chosen by the caller at exchange time when the rule is enabled for more
  than one). For rules enabled via `workspace_ids` or
  `applies_to_all_workspaces`, the target service account must be a member
  of that workspace (it is implicitly a member of the default workspace);
  rules carrying only the legacy `workspace_id` binding do not enforce
  this.

  - `type: "federation_rule"`

    default: federation_rule

  - `id: string`

    Tagged ID of the federation rule.

  - `applies_to_all_workspaces: boolean`

    When true, this rule is enabled for every workspace in the org (including ones created after the rule). `workspace_ids` is ignored at exchange time.

  - `archived_at: string or null`

    If set, this rule is archived and rejects token exchange.

    format: date-time

  - `archived_by_actor_id: string or null`

    Tagged ID (`user_`/`svac_`) of the actor that archived this rule.

  - `attributes: map[string] or null`

    CEL expressions extracting named values from claims. Not yet supported; always null.

  - `created_at: string`

    When this rule was created.

    format: date-time

  - `created_by_actor_id: string or null`

    Tagged ID (`user_`/`svac_`) of the actor that created this rule.

  - `description: string or null`

    Optional free-text description.

  - `issuer_id: string`

    Tagged ID of the issuer whose tokens this rule accepts.

  - `issuer_name: string or null`

    Issuer's display name at read time.

  - `match: BetaFederationRuleMatch`

    Conditions the verified JWT must satisfy for this rule to apply. All populated matcher fields must pass.

    - `audience: optional string or null`

      Exact match against the `aud` claim (any element if array). When omitted, the JWT's `aud` must still equal Anthropic's expected audience for the issuer; setting this field overrides that default.

      maxLength: 1024

    - `claims: optional map[string] or null`

      Exact-match `{claim: value}` pairs against top-level claims. Only string-valued claims can be matched; use `condition` for non-string claims.

    - `condition: optional string or null`

      CEL expression over claims for logic the structural fields can't express. Must evaluate to a boolean and may reference only the `claims` variable; a constant-true expression (such as `true`) is rejected with 400.

      maxLength: 4096

    - `subject_prefix: optional string or null`

      Match the verified JWT `sub` claim. Exact match unless the value ends with `*`, in which case it is a prefix match. Example: `repo:my-org/my-repo:ref:refs/heads/main`.

      maxLength: 1024

  - `name: string`

    Admin-chosen slug identifier.

  - `oauth_scope: string`

    Space-separated OAuth scopes granted on the minted token.

  - `target: BetaServiceAccountTarget`

    What this rule targets. Check `type` before reading the other fields. Tokens minted via a rule whose target `type` is `service_account` act as that service account.

    - `type: "service_account"`

    - `service_account_id: string`

      Tagged ID of the service account to mint tokens for.

    - `service_account_name: optional string or null`

      Service account's display name at read time. Ignored on writes.

  - `token_lifetime_seconds: number`

    Lifetime in seconds of access tokens minted via this rule. Minted tokens are capped at `max(60, min(this value, 2 × remaining assertion validity))` seconds.

  - `updated_at: string`

    When this rule was last updated.

    format: date-time

  - `updated_by_actor_id: string or null`

    Tagged ID (`user_`/`svac_`) of the actor that last updated this rule.

  - `workspace_id: string or null`

    Legacy single-workspace binding. Prefer `workspace_ids` and the `/federation_rules/{federation_rule_id}/workspaces` sub-resource for managing workspace enablement.

  - `workspace_ids: array of string`

    Tagged IDs of the workspaces this rule is enabled for. May be empty for older rules that only carry the legacy `workspace_id` binding. Ignored at exchange time when `applies_to_all_workspaces` is true (the list may still be non-empty).

#### Errors

Any method can also return the general [HTTP errors](https://platform.claude.com/docs/en/api/errors?sdk=http).

Each code below is the value of `error.details.error_code` in the response body.

- `sandbox_egress_restricted` (HTTP status 403)

  The request came from a Claude sandbox with restricted network access, which is not allowed to make this request. Send it from outside the sandbox, or from a sandbox with unrestricted network access.

#### Example

```bash
curl https://api.anthropic.com/v1/organizations/federation_rules \
    -H 'Content-Type: application/json' \
    -H 'anthropic-version: 2026-10-21' \
    -H "Authorization: Bearer $ANTHROPIC_API_KEY" \
    -d '{
          "issuer_id": "fdis_01SDCCSbTxrXDpWc1phhtcfK",
          "match": {
            "claims": {
              "event_name": "push",
              "ref": "refs/heads/main",
              "repository_id": "123456789",
              "repository_owner_id": "987654321"
            }
          },
          "name": "prod-deploy-pipeline",
          "oauth_scope": "workspace:developer",
          "target": {
            "service_account_id": "svac_01SDCCSbTxrXDpWc1phhtcfK",
            "type": "service_account"
          },
          "workspace_id": "wrkspc_01AbCdEfGhJkLmNpQrStUvWx"
        }'
```

##### Response (200)

```json
{
  "id": "fdrl_01SDCCSbTxrXDpWc1phhtcfK",
  "applies_to_all_workspaces": true,
  "archived_at": "2019-12-27T18:11:19.117Z",
  "archived_by_actor_id": "archived_by_actor_id",
  "attributes": {
    "foo": "string"
  },
  "created_at": "2024-10-30T23:58:27.427722Z",
  "created_by_actor_id": "created_by_actor_id",
  "description": "description",
  "issuer_id": "issuer_id",
  "issuer_name": "issuer_name",
  "match": {
    "audience": "audience",
    "claims": {
      "foo": "string"
    },
    "condition": "condition",
    "subject_prefix": "subject_prefix"
  },
  "name": "prod-deploy-pipeline",
  "oauth_scope": "oauth_scope",
  "target": {
    "service_account_id": "svac_01SDCCSbTxrXDpWc1phhtcfK",
    "type": "service_account",
    "service_account_name": "service_account_name"
  },
  "token_lifetime_seconds": 0,
  "type": "federation_rule",
  "updated_at": "2024-10-30T23:58:27.427722Z",
  "updated_by_actor_id": "updated_by_actor_id",
  "workspace_id": "workspace_id",
  "workspace_ids": [
    "string"
  ]
}
```

### List Federation Rules

**GET** `/v1/organizations/federation_rules`

**Requires an OAuth access token with the `org:admin` scope**, from `ant auth login --scope org:admin` or a workload identity federation rule; Admin API keys are not accepted. See [Manage WIF with the Admin API](https://platform.claude.com/docs/en/manage-claude/wif-admin-api?sdk=http).

List federation rules in your organization.

Optionally filter by issuer with `issuer_id`. Archived rules are excluded
unless `include_archived=true`.

#### Query parameters

- `include_archived: optional boolean`

  Include archived resources. Defaults to false.

  default: false

- `issuer_id: optional string`

  Filter to rules referencing this federation issuer.

- `limit: optional number`

  Number of results per page.

  default: 20, minimum: 1, maximum: 100

- `page: optional string`

  Opaque cursor from a previous response's `next_page`.

#### Headers

- `"anthropic-version": optional string`

  The version of the Claude API you want to use.

  Read more about versioning and our version history [here](https://platform.claude.com/docs/en/api/versioning?sdk=http).

- `"anthropic-beta": optional array of AnthropicBeta`

  Optional header to specify the beta version(s) you want to use.

  - `string`

  - `"computer-use-2024-10-22"`

  - `"computer-use-2025-01-24"`

  - `"output-128k-2025-02-19"`

  - `"mcp-client-2025-04-04"`

  - `"mcp-client-2025-11-20"`

  - `"dev-full-thinking-2025-05-14"`

  - `"interleaved-thinking-2025-05-14"`

  - `"code-execution-2025-05-22"`

  - `"context-1m-2025-08-07"`

  - `"context-management-2025-06-27"`

  - `"model-context-window-exceeded-2025-08-26"`

  - `"fast-mode-2026-02-01"`

  - `"output-300k-2026-03-24"`

  - `"user-profiles-2026-03-24"`

  - `"user-profiles-2026-08-18"`

  - `"user-profiles-2026-09-04"`

  - `"advisor-tool-2026-03-01"`

  - `"managed-agents-2026-04-01"`

  - `"dreaming-2026-04-21"`

  - `"thinking-token-count-2026-05-13"`

  - `"server-side-fallback-2026-06-01"`

  - `"server-side-fallback-2026-07-01"`

  - `"fallback-credit-2026-06-01"`

  - `"fallback-credit-2026-07-01"`

  - `"agent-memory-2026-07-22"`

  - `"mid-conversation-tool-changes-2026-07-01"`

  - `"compact-2026-01-12"`

  - `"computer-use-2025-11-24"`

  - `"mcp-tunnels-2026-06-22"`

  - `"structured-outputs-2025-11-13"`

  - `"task-budgets-2026-03-13"`

  - `"thinking-display-updates-2026-08-18"`

  - `"mid-conversation-output-config-2026-07-01"`

  - `"thinking-binding-controls-2026-08-01"`

  - `"mid-conversation-system-clear-at-2026-08-21"`

  - `"compact-2026-09-04"`

  - `"inline-tools-2026-09-15"`

  - `"mcp-client-2026-09-15"`

  - `"ce-plugins-2026-09-01"`

  - `"spend-limit-reads-2026-09-26"`

  - `"telemetry-destinations-2026-08-11"`

  - `"webhooks-2026-10-07"`

  - `"admin-user-sign-out-2026-10-08"`

  - `"message-threads-2026-08-12"`

  - `"analytics-usage-cost-2026-08-24"`

  - `"experimental-claude-tag-2026-10-21"`

  - `"admin-ip-allowlist-2026-10-22"`

  - `"ce-claude-code-managed-settings-2026-10-06"`

  - `"ce-connectors-2026-09-16"`

  - `"ce-project-tags-2026-10-09"`

  - `"efs-2026-10-01"`

  - `"google-managed-data-controls-2026-09-01"`

  - `"mcp-client-2026-11-21"`

  - `"platform-efs-attestation-2026-11-05"`

  - `"resumption-2026-10-08"`

  - `"thinking-display-titles-2026-12-01"`

  - `"user-profiles-billing-2026-10-01"`

#### Returns

- `data: array of BetaFederationRule`

  - `type: "federation_rule"`

    default: federation_rule

  - `id: string`

    Tagged ID of the federation rule.

  - `applies_to_all_workspaces: boolean`

    When true, this rule is enabled for every workspace in the org (including ones created after the rule). `workspace_ids` is ignored at exchange time.

  - `archived_at: string or null`

    If set, this rule is archived and rejects token exchange.

    format: date-time

  - `archived_by_actor_id: string or null`

    Tagged ID (`user_`/`svac_`) of the actor that archived this rule.

  - `attributes: map[string] or null`

    CEL expressions extracting named values from claims. Not yet supported; always null.

  - `created_at: string`

    When this rule was created.

    format: date-time

  - `created_by_actor_id: string or null`

    Tagged ID (`user_`/`svac_`) of the actor that created this rule.

  - `description: string or null`

    Optional free-text description.

  - `issuer_id: string`

    Tagged ID of the issuer whose tokens this rule accepts.

  - `issuer_name: string or null`

    Issuer's display name at read time.

  - `match: BetaFederationRuleMatch`

    Conditions the verified JWT must satisfy for this rule to apply. All populated matcher fields must pass.

    - `audience: optional string or null`

      Exact match against the `aud` claim (any element if array). When omitted, the JWT's `aud` must still equal Anthropic's expected audience for the issuer; setting this field overrides that default.

      maxLength: 1024

    - `claims: optional map[string] or null`

      Exact-match `{claim: value}` pairs against top-level claims. Only string-valued claims can be matched; use `condition` for non-string claims.

    - `condition: optional string or null`

      CEL expression over claims for logic the structural fields can't express. Must evaluate to a boolean and may reference only the `claims` variable; a constant-true expression (such as `true`) is rejected with 400.

      maxLength: 4096

    - `subject_prefix: optional string or null`

      Match the verified JWT `sub` claim. Exact match unless the value ends with `*`, in which case it is a prefix match. Example: `repo:my-org/my-repo:ref:refs/heads/main`.

      maxLength: 1024

  - `name: string`

    Admin-chosen slug identifier.

  - `oauth_scope: string`

    Space-separated OAuth scopes granted on the minted token.

  - `target: BetaServiceAccountTarget`

    What this rule targets. Check `type` before reading the other fields. Tokens minted via a rule whose target `type` is `service_account` act as that service account.

    - `type: "service_account"`

    - `service_account_id: string`

      Tagged ID of the service account to mint tokens for.

    - `service_account_name: optional string or null`

      Service account's display name at read time. Ignored on writes.

  - `token_lifetime_seconds: number`

    Lifetime in seconds of access tokens minted via this rule. Minted tokens are capped at `max(60, min(this value, 2 × remaining assertion validity))` seconds.

  - `updated_at: string`

    When this rule was last updated.

    format: date-time

  - `updated_by_actor_id: string or null`

    Tagged ID (`user_`/`svac_`) of the actor that last updated this rule.

  - `workspace_id: string or null`

    Legacy single-workspace binding. Prefer `workspace_ids` and the `/federation_rules/{federation_rule_id}/workspaces` sub-resource for managing workspace enablement.

  - `workspace_ids: array of string`

    Tagged IDs of the workspaces this rule is enabled for. May be empty for older rules that only carry the legacy `workspace_id` binding. Ignored at exchange time when `applies_to_all_workspaces` is true (the list may still be non-empty).

- `next_page: string or null`

  Opaque cursor for the next page, or null if no more results.

#### Example

```bash
curl https://api.anthropic.com/v1/organizations/federation_rules \
    -H 'anthropic-version: 2026-10-21' \
    -H "Authorization: Bearer $ANTHROPIC_API_KEY"
```

##### Response (200)

```json
{
  "data": [
    {
      "id": "fdrl_01SDCCSbTxrXDpWc1phhtcfK",
      "applies_to_all_workspaces": true,
      "archived_at": "2019-12-27T18:11:19.117Z",
      "archived_by_actor_id": "archived_by_actor_id",
      "attributes": {
        "foo": "string"
      },
      "created_at": "2024-10-30T23:58:27.427722Z",
      "created_by_actor_id": "created_by_actor_id",
      "description": "description",
      "issuer_id": "issuer_id",
      "issuer_name": "issuer_name",
      "match": {
        "audience": "audience",
        "claims": {
          "foo": "string"
        },
        "condition": "condition",
        "subject_prefix": "subject_prefix"
      },
      "name": "prod-deploy-pipeline",
      "oauth_scope": "oauth_scope",
      "target": {
        "service_account_id": "svac_01SDCCSbTxrXDpWc1phhtcfK",
        "type": "service_account",
        "service_account_name": "service_account_name"
      },
      "token_lifetime_seconds": 0,
      "type": "federation_rule",
      "updated_at": "2024-10-30T23:58:27.427722Z",
      "updated_by_actor_id": "updated_by_actor_id",
      "workspace_id": "workspace_id",
      "workspace_ids": [
        "string"
      ]
    }
  ],
  "next_page": "next_page"
}
```

### Get Federation Rule

**GET** `/v1/organizations/federation_rules/{federation_rule_id}`

**Requires an OAuth access token with the `org:admin` scope**, from `ant auth login --scope org:admin` or a workload identity federation rule; Admin API keys are not accepted. See [Manage WIF with the Admin API](https://platform.claude.com/docs/en/manage-claude/wif-admin-api?sdk=http).

Retrieve a federation rule by its ID (`fdrl_...`).

#### Path parameters

- `federation_rule_id: string`

  ID of the federation rule.

#### Headers

- `"anthropic-version": optional string`

  The version of the Claude API you want to use.

  Read more about versioning and our version history [here](https://platform.claude.com/docs/en/api/versioning?sdk=http).

- `"anthropic-beta": optional array of AnthropicBeta`

  Optional header to specify the beta version(s) you want to use.

  - `string`

  - `"computer-use-2024-10-22"`

  - `"computer-use-2025-01-24"`

  - `"output-128k-2025-02-19"`

  - `"mcp-client-2025-04-04"`

  - `"mcp-client-2025-11-20"`

  - `"dev-full-thinking-2025-05-14"`

  - `"interleaved-thinking-2025-05-14"`

  - `"code-execution-2025-05-22"`

  - `"context-1m-2025-08-07"`

  - `"context-management-2025-06-27"`

  - `"model-context-window-exceeded-2025-08-26"`

  - `"fast-mode-2026-02-01"`

  - `"output-300k-2026-03-24"`

  - `"user-profiles-2026-03-24"`

  - `"user-profiles-2026-08-18"`

  - `"user-profiles-2026-09-04"`

  - `"advisor-tool-2026-03-01"`

  - `"managed-agents-2026-04-01"`

  - `"dreaming-2026-04-21"`

  - `"thinking-token-count-2026-05-13"`

  - `"server-side-fallback-2026-06-01"`

  - `"server-side-fallback-2026-07-01"`

  - `"fallback-credit-2026-06-01"`

  - `"fallback-credit-2026-07-01"`

  - `"agent-memory-2026-07-22"`

  - `"mid-conversation-tool-changes-2026-07-01"`

  - `"compact-2026-01-12"`

  - `"computer-use-2025-11-24"`

  - `"mcp-tunnels-2026-06-22"`

  - `"structured-outputs-2025-11-13"`

  - `"task-budgets-2026-03-13"`

  - `"thinking-display-updates-2026-08-18"`

  - `"mid-conversation-output-config-2026-07-01"`

  - `"thinking-binding-controls-2026-08-01"`

  - `"mid-conversation-system-clear-at-2026-08-21"`

  - `"compact-2026-09-04"`

  - `"inline-tools-2026-09-15"`

  - `"mcp-client-2026-09-15"`

  - `"ce-plugins-2026-09-01"`

  - `"spend-limit-reads-2026-09-26"`

  - `"telemetry-destinations-2026-08-11"`

  - `"webhooks-2026-10-07"`

  - `"admin-user-sign-out-2026-10-08"`

  - `"message-threads-2026-08-12"`

  - `"analytics-usage-cost-2026-08-24"`

  - `"experimental-claude-tag-2026-10-21"`

  - `"admin-ip-allowlist-2026-10-22"`

  - `"ce-claude-code-managed-settings-2026-10-06"`

  - `"ce-connectors-2026-09-16"`

  - `"ce-project-tags-2026-10-09"`

  - `"efs-2026-10-01"`

  - `"google-managed-data-controls-2026-09-01"`

  - `"mcp-client-2026-11-21"`

  - `"platform-efs-attestation-2026-11-05"`

  - `"resumption-2026-10-08"`

  - `"thinking-display-titles-2026-12-01"`

  - `"user-profiles-billing-2026-10-01"`

#### Returns

- `BetaFederationRule object`

  Authorization rule binding an external OIDC identity to Anthropic.

  Evaluates the match conditions and mints an OAuth access token for the
  resolved target, scoped to a single workspace where the rule is enabled
  (chosen by the caller at exchange time when the rule is enabled for more
  than one). For rules enabled via `workspace_ids` or
  `applies_to_all_workspaces`, the target service account must be a member
  of that workspace (it is implicitly a member of the default workspace);
  rules carrying only the legacy `workspace_id` binding do not enforce
  this.

  - `type: "federation_rule"`

    default: federation_rule

  - `id: string`

    Tagged ID of the federation rule.

  - `applies_to_all_workspaces: boolean`

    When true, this rule is enabled for every workspace in the org (including ones created after the rule). `workspace_ids` is ignored at exchange time.

  - `archived_at: string or null`

    If set, this rule is archived and rejects token exchange.

    format: date-time

  - `archived_by_actor_id: string or null`

    Tagged ID (`user_`/`svac_`) of the actor that archived this rule.

  - `attributes: map[string] or null`

    CEL expressions extracting named values from claims. Not yet supported; always null.

  - `created_at: string`

    When this rule was created.

    format: date-time

  - `created_by_actor_id: string or null`

    Tagged ID (`user_`/`svac_`) of the actor that created this rule.

  - `description: string or null`

    Optional free-text description.

  - `issuer_id: string`

    Tagged ID of the issuer whose tokens this rule accepts.

  - `issuer_name: string or null`

    Issuer's display name at read time.

  - `match: BetaFederationRuleMatch`

    Conditions the verified JWT must satisfy for this rule to apply. All populated matcher fields must pass.

    - `audience: optional string or null`

      Exact match against the `aud` claim (any element if array). When omitted, the JWT's `aud` must still equal Anthropic's expected audience for the issuer; setting this field overrides that default.

      maxLength: 1024

    - `claims: optional map[string] or null`

      Exact-match `{claim: value}` pairs against top-level claims. Only string-valued claims can be matched; use `condition` for non-string claims.

    - `condition: optional string or null`

      CEL expression over claims for logic the structural fields can't express. Must evaluate to a boolean and may reference only the `claims` variable; a constant-true expression (such as `true`) is rejected with 400.

      maxLength: 4096

    - `subject_prefix: optional string or null`

      Match the verified JWT `sub` claim. Exact match unless the value ends with `*`, in which case it is a prefix match. Example: `repo:my-org/my-repo:ref:refs/heads/main`.

      maxLength: 1024

  - `name: string`

    Admin-chosen slug identifier.

  - `oauth_scope: string`

    Space-separated OAuth scopes granted on the minted token.

  - `target: BetaServiceAccountTarget`

    What this rule targets. Check `type` before reading the other fields. Tokens minted via a rule whose target `type` is `service_account` act as that service account.

    - `type: "service_account"`

    - `service_account_id: string`

      Tagged ID of the service account to mint tokens for.

    - `service_account_name: optional string or null`

      Service account's display name at read time. Ignored on writes.

  - `token_lifetime_seconds: number`

    Lifetime in seconds of access tokens minted via this rule. Minted tokens are capped at `max(60, min(this value, 2 × remaining assertion validity))` seconds.

  - `updated_at: string`

    When this rule was last updated.

    format: date-time

  - `updated_by_actor_id: string or null`

    Tagged ID (`user_`/`svac_`) of the actor that last updated this rule.

  - `workspace_id: string or null`

    Legacy single-workspace binding. Prefer `workspace_ids` and the `/federation_rules/{federation_rule_id}/workspaces` sub-resource for managing workspace enablement.

  - `workspace_ids: array of string`

    Tagged IDs of the workspaces this rule is enabled for. May be empty for older rules that only carry the legacy `workspace_id` binding. Ignored at exchange time when `applies_to_all_workspaces` is true (the list may still be non-empty).

#### Example

```bash
curl https://api.anthropic.com/v1/organizations/federation_rules/$FEDERATION_RULE_ID \
    -H 'anthropic-version: 2026-10-21' \
    -H "Authorization: Bearer $ANTHROPIC_API_KEY"
```

##### Response (200)

```json
{
  "id": "fdrl_01SDCCSbTxrXDpWc1phhtcfK",
  "applies_to_all_workspaces": true,
  "archived_at": "2019-12-27T18:11:19.117Z",
  "archived_by_actor_id": "archived_by_actor_id",
  "attributes": {
    "foo": "string"
  },
  "created_at": "2024-10-30T23:58:27.427722Z",
  "created_by_actor_id": "created_by_actor_id",
  "description": "description",
  "issuer_id": "issuer_id",
  "issuer_name": "issuer_name",
  "match": {
    "audience": "audience",
    "claims": {
      "foo": "string"
    },
    "condition": "condition",
    "subject_prefix": "subject_prefix"
  },
  "name": "prod-deploy-pipeline",
  "oauth_scope": "oauth_scope",
  "target": {
    "service_account_id": "svac_01SDCCSbTxrXDpWc1phhtcfK",
    "type": "service_account",
    "service_account_name": "service_account_name"
  },
  "token_lifetime_seconds": 0,
  "type": "federation_rule",
  "updated_at": "2024-10-30T23:58:27.427722Z",
  "updated_by_actor_id": "updated_by_actor_id",
  "workspace_id": "workspace_id",
  "workspace_ids": [
    "string"
  ]
}
```

### Update Federation Rule

**POST** `/v1/organizations/federation_rules/{federation_rule_id}`

**Requires an OAuth access token with the `org:admin` scope**, from `ant auth login --scope org:admin` or a workload identity federation rule; Admin API keys are not accepted. See [Manage WIF with the Admin API](https://platform.claude.com/docs/en/manage-claude/wif-admin-api?sdk=http).

Partially update a federation rule.

`issuer_id` is immutable. `match` and `target` are replaced as whole
objects when set. Referenced service accounts and workspaces must exist
in your organization; invalid references are rejected with a 400 error.
Archived rules cannot be updated; this returns 400. Create a new rule
instead. Rules on well-known shared issuers (GitHub Actions, GitLab,
Buildkite, Terraform Cloud, Google) must constrain tenant identity via
an identity-bearing claim, a tenant-pinning subject prefix (such as
`repo:YOUR_ORG/...`), or a CEL condition referencing one of those
identity claims (e.g. `claims.repository_owner`). On these issuers the
requirement is re-checked on every update; if an existing rule's stored
match does not yet constrain tenant identity, any update (even a rename
or description change) must also supply a conforming `match` in the same
request. With an OAuth token, you can
manage rules whose `oauth_scope` is `workspace:developer` or
`workspace:inference`. For other scopes, you may need a Console session. See
[Permissions and
constraints](https://platform.claude.com/docs/en/manage-claude/wif-admin-api?sdk=http#permissions-and-constraints).

#### Path parameters

- `federation_rule_id: string`

  ID of the federation rule to update.

#### Headers

- `"anthropic-version": optional string`

  The version of the Claude API you want to use.

  Read more about versioning and our version history [here](https://platform.claude.com/docs/en/api/versioning?sdk=http).

- `"anthropic-beta": optional array of AnthropicBeta`

  Optional header to specify the beta version(s) you want to use.

  - `string`

  - `"computer-use-2024-10-22"`

  - `"computer-use-2025-01-24"`

  - `"output-128k-2025-02-19"`

  - `"mcp-client-2025-04-04"`

  - `"mcp-client-2025-11-20"`

  - `"dev-full-thinking-2025-05-14"`

  - `"interleaved-thinking-2025-05-14"`

  - `"code-execution-2025-05-22"`

  - `"context-1m-2025-08-07"`

  - `"context-management-2025-06-27"`

  - `"model-context-window-exceeded-2025-08-26"`

  - `"fast-mode-2026-02-01"`

  - `"output-300k-2026-03-24"`

  - `"user-profiles-2026-03-24"`

  - `"user-profiles-2026-08-18"`

  - `"user-profiles-2026-09-04"`

  - `"advisor-tool-2026-03-01"`

  - `"managed-agents-2026-04-01"`

  - `"dreaming-2026-04-21"`

  - `"thinking-token-count-2026-05-13"`

  - `"server-side-fallback-2026-06-01"`

  - `"server-side-fallback-2026-07-01"`

  - `"fallback-credit-2026-06-01"`

  - `"fallback-credit-2026-07-01"`

  - `"agent-memory-2026-07-22"`

  - `"mid-conversation-tool-changes-2026-07-01"`

  - `"compact-2026-01-12"`

  - `"computer-use-2025-11-24"`

  - `"mcp-tunnels-2026-06-22"`

  - `"structured-outputs-2025-11-13"`

  - `"task-budgets-2026-03-13"`

  - `"thinking-display-updates-2026-08-18"`

  - `"mid-conversation-output-config-2026-07-01"`

  - `"thinking-binding-controls-2026-08-01"`

  - `"mid-conversation-system-clear-at-2026-08-21"`

  - `"compact-2026-09-04"`

  - `"inline-tools-2026-09-15"`

  - `"mcp-client-2026-09-15"`

  - `"ce-plugins-2026-09-01"`

  - `"spend-limit-reads-2026-09-26"`

  - `"telemetry-destinations-2026-08-11"`

  - `"webhooks-2026-10-07"`

  - `"admin-user-sign-out-2026-10-08"`

  - `"message-threads-2026-08-12"`

  - `"analytics-usage-cost-2026-08-24"`

  - `"experimental-claude-tag-2026-10-21"`

  - `"admin-ip-allowlist-2026-10-22"`

  - `"ce-claude-code-managed-settings-2026-10-06"`

  - `"ce-connectors-2026-09-16"`

  - `"ce-project-tags-2026-10-09"`

  - `"efs-2026-10-01"`

  - `"google-managed-data-controls-2026-09-01"`

  - `"mcp-client-2026-11-21"`

  - `"platform-efs-attestation-2026-11-05"`

  - `"resumption-2026-10-08"`

  - `"thinking-display-titles-2026-12-01"`

  - `"user-profiles-billing-2026-10-01"`

#### Body parameters

- `applies_to_all_workspaces: optional boolean or null`

  When true, enables this rule for every workspace in the org (including workspaces created later). Setting `false` is rejected with 400 if no workspace would remain enabled; a rule with only a legacy `workspace_id` binding continues to mint.

- `attributes: optional map[string] or null`

  Replaces the CEL expressions `{name: expr}` extracting named values from claims. Send null to clear them. Not yet supported; any non-empty value is rejected with 400.

- `description: optional string or null`

  Replaces the description. Omit to leave unchanged; send `null` to clear (the field is stored as an empty string).

  maxLength: 2000

- `match: optional BetaFederationRuleMatch or null`

  Replaces the entire match object. All populated matcher fields must pass.

  - `audience: optional string or null`

    Exact match against the `aud` claim (any element if array). When omitted, the JWT's `aud` must still equal Anthropic's expected audience for the issuer; setting this field overrides that default.

    maxLength: 1024

  - `claims: optional map[string] or null`

    Exact-match `{claim: value}` pairs against top-level claims. Only string-valued claims can be matched; use `condition` for non-string claims.

  - `condition: optional string or null`

    CEL expression over claims for logic the structural fields can't express. Must evaluate to a boolean and may reference only the `claims` variable; a constant-true expression (such as `true`) is rejected with 400.

    maxLength: 4096

  - `subject_prefix: optional string or null`

    Match the verified JWT `sub` claim. Exact match unless the value ends with `*`, in which case it is a prefix match. Example: `repo:my-org/my-repo:ref:refs/heads/main`.

    maxLength: 1024

- `name: optional string or null`

  Replaces the slug identifier (lowercase, digits, hyphens). Unique within the organization; a duplicate name returns 409.

  minLength: 1, maxLength: 255

- `oauth_scope: optional string or null`

  Replaces the space-separated OAuth scopes granted on minted tokens. With an OAuth token, you can set `workspace:developer` or `workspace:inference`. To set other scopes, such as `org:admin`, you may need a Console session. See [Permissions and constraints](https://platform.claude.com/docs/en/manage-claude/wif-admin-api?sdk=http#permissions-and-constraints).

  minLength: 1

- `target: optional BetaServiceAccountTarget or null`

  Replaces the entire target object. Currently always a `service_account` target.

  - `type: "service_account"`

  - `service_account_id: string`

    Tagged ID of the service account to mint tokens for.

  - `service_account_name: optional string or null`

    Service account's display name at read time. Ignored on writes.

- `token_lifetime_seconds: optional number or null`

  Replaces the lifetime in seconds for access tokens minted via this rule (60-86400). Minted tokens are capped at `max(60, min(this value, 2 × remaining assertion validity))` seconds.

  minimum: 60, maximum: 86400

- `workspace_id: optional string or null`

  Replaces the existing single workspace enablement (the previous one is removed). Rejected with 400 if the rule is enabled for more than one workspace; use the `/federation_rules/{federation_rule_id}/workspaces` sub-resource instead.

#### Returns

- `BetaFederationRule object`

  Authorization rule binding an external OIDC identity to Anthropic.

  Evaluates the match conditions and mints an OAuth access token for the
  resolved target, scoped to a single workspace where the rule is enabled
  (chosen by the caller at exchange time when the rule is enabled for more
  than one). For rules enabled via `workspace_ids` or
  `applies_to_all_workspaces`, the target service account must be a member
  of that workspace (it is implicitly a member of the default workspace);
  rules carrying only the legacy `workspace_id` binding do not enforce
  this.

  - `type: "federation_rule"`

    default: federation_rule

  - `id: string`

    Tagged ID of the federation rule.

  - `applies_to_all_workspaces: boolean`

    When true, this rule is enabled for every workspace in the org (including ones created after the rule). `workspace_ids` is ignored at exchange time.

  - `archived_at: string or null`

    If set, this rule is archived and rejects token exchange.

    format: date-time

  - `archived_by_actor_id: string or null`

    Tagged ID (`user_`/`svac_`) of the actor that archived this rule.

  - `attributes: map[string] or null`

    CEL expressions extracting named values from claims. Not yet supported; always null.

  - `created_at: string`

    When this rule was created.

    format: date-time

  - `created_by_actor_id: string or null`

    Tagged ID (`user_`/`svac_`) of the actor that created this rule.

  - `description: string or null`

    Optional free-text description.

  - `issuer_id: string`

    Tagged ID of the issuer whose tokens this rule accepts.

  - `issuer_name: string or null`

    Issuer's display name at read time.

  - `match: BetaFederationRuleMatch`

    Conditions the verified JWT must satisfy for this rule to apply. All populated matcher fields must pass.

    - `audience: optional string or null`

      Exact match against the `aud` claim (any element if array). When omitted, the JWT's `aud` must still equal Anthropic's expected audience for the issuer; setting this field overrides that default.

      maxLength: 1024

    - `claims: optional map[string] or null`

      Exact-match `{claim: value}` pairs against top-level claims. Only string-valued claims can be matched; use `condition` for non-string claims.

    - `condition: optional string or null`

      CEL expression over claims for logic the structural fields can't express. Must evaluate to a boolean and may reference only the `claims` variable; a constant-true expression (such as `true`) is rejected with 400.

      maxLength: 4096

    - `subject_prefix: optional string or null`

      Match the verified JWT `sub` claim. Exact match unless the value ends with `*`, in which case it is a prefix match. Example: `repo:my-org/my-repo:ref:refs/heads/main`.

      maxLength: 1024

  - `name: string`

    Admin-chosen slug identifier.

  - `oauth_scope: string`

    Space-separated OAuth scopes granted on the minted token.

  - `target: BetaServiceAccountTarget`

    What this rule targets. Check `type` before reading the other fields. Tokens minted via a rule whose target `type` is `service_account` act as that service account.

    - `type: "service_account"`

    - `service_account_id: string`

      Tagged ID of the service account to mint tokens for.

    - `service_account_name: optional string or null`

      Service account's display name at read time. Ignored on writes.

  - `token_lifetime_seconds: number`

    Lifetime in seconds of access tokens minted via this rule. Minted tokens are capped at `max(60, min(this value, 2 × remaining assertion validity))` seconds.

  - `updated_at: string`

    When this rule was last updated.

    format: date-time

  - `updated_by_actor_id: string or null`

    Tagged ID (`user_`/`svac_`) of the actor that last updated this rule.

  - `workspace_id: string or null`

    Legacy single-workspace binding. Prefer `workspace_ids` and the `/federation_rules/{federation_rule_id}/workspaces` sub-resource for managing workspace enablement.

  - `workspace_ids: array of string`

    Tagged IDs of the workspaces this rule is enabled for. May be empty for older rules that only carry the legacy `workspace_id` binding. Ignored at exchange time when `applies_to_all_workspaces` is true (the list may still be non-empty).

#### Errors

Any method can also return the general [HTTP errors](https://platform.claude.com/docs/en/api/errors?sdk=http).

Each code below is the value of `error.details.error_code` in the response body.

- `sandbox_egress_restricted` (HTTP status 403)

  The request came from a Claude sandbox with restricted network access, which is not allowed to make this request. Send it from outside the sandbox, or from a sandbox with unrestricted network access.

#### Example

```bash
curl https://api.anthropic.com/v1/organizations/federation_rules/$FEDERATION_RULE_ID \
    -H 'Content-Type: application/json' \
    -H 'anthropic-version: 2026-10-21' \
    -H "Authorization: Bearer $ANTHROPIC_API_KEY" \
    -d '{}'
```

##### Response (200)

```json
{
  "id": "fdrl_01SDCCSbTxrXDpWc1phhtcfK",
  "applies_to_all_workspaces": true,
  "archived_at": "2019-12-27T18:11:19.117Z",
  "archived_by_actor_id": "archived_by_actor_id",
  "attributes": {
    "foo": "string"
  },
  "created_at": "2024-10-30T23:58:27.427722Z",
  "created_by_actor_id": "created_by_actor_id",
  "description": "description",
  "issuer_id": "issuer_id",
  "issuer_name": "issuer_name",
  "match": {
    "audience": "audience",
    "claims": {
      "foo": "string"
    },
    "condition": "condition",
    "subject_prefix": "subject_prefix"
  },
  "name": "prod-deploy-pipeline",
  "oauth_scope": "oauth_scope",
  "target": {
    "service_account_id": "svac_01SDCCSbTxrXDpWc1phhtcfK",
    "type": "service_account",
    "service_account_name": "service_account_name"
  },
  "token_lifetime_seconds": 0,
  "type": "federation_rule",
  "updated_at": "2024-10-30T23:58:27.427722Z",
  "updated_by_actor_id": "updated_by_actor_id",
  "workspace_id": "workspace_id",
  "workspace_ids": [
    "string"
  ]
}
```

### Archive Federation Rule

**POST** `/v1/organizations/federation_rules/{federation_rule_id}/archive`

**Requires an OAuth access token with the `org:admin` scope**, from `ant auth login --scope org:admin` or a workload identity federation rule; Admin API keys are not accepted. See [Manage WIF with the Admin API](https://platform.claude.com/docs/en/manage-claude/wif-admin-api?sdk=http).

Archive a federation rule.

Token exchange through this rule stops immediately. Idempotent;
re-archiving returns the rule with its original `archived_at`. Archiving
clears the rule's workspace targeting (`workspace_id` and
`workspace_ids` are emptied). Tokens already minted before archive
remain valid until they expire. With an OAuth token, you can
manage rules whose `oauth_scope` is `workspace:developer` or
`workspace:inference`. For other scopes, you may need a Console session. See
[Permissions and
constraints](https://platform.claude.com/docs/en/manage-claude/wif-admin-api?sdk=http#permissions-and-constraints).

#### Path parameters

- `federation_rule_id: string`

  ID of the federation rule to archive.

#### Headers

- `"anthropic-version": optional string`

  The version of the Claude API you want to use.

  Read more about versioning and our version history [here](https://platform.claude.com/docs/en/api/versioning?sdk=http).

- `"anthropic-beta": optional array of AnthropicBeta`

  Optional header to specify the beta version(s) you want to use.

  - `string`

  - `"computer-use-2024-10-22"`

  - `"computer-use-2025-01-24"`

  - `"output-128k-2025-02-19"`

  - `"mcp-client-2025-04-04"`

  - `"mcp-client-2025-11-20"`

  - `"dev-full-thinking-2025-05-14"`

  - `"interleaved-thinking-2025-05-14"`

  - `"code-execution-2025-05-22"`

  - `"context-1m-2025-08-07"`

  - `"context-management-2025-06-27"`

  - `"model-context-window-exceeded-2025-08-26"`

  - `"fast-mode-2026-02-01"`

  - `"output-300k-2026-03-24"`

  - `"user-profiles-2026-03-24"`

  - `"user-profiles-2026-08-18"`

  - `"user-profiles-2026-09-04"`

  - `"advisor-tool-2026-03-01"`

  - `"managed-agents-2026-04-01"`

  - `"dreaming-2026-04-21"`

  - `"thinking-token-count-2026-05-13"`

  - `"server-side-fallback-2026-06-01"`

  - `"server-side-fallback-2026-07-01"`

  - `"fallback-credit-2026-06-01"`

  - `"fallback-credit-2026-07-01"`

  - `"agent-memory-2026-07-22"`

  - `"mid-conversation-tool-changes-2026-07-01"`

  - `"compact-2026-01-12"`

  - `"computer-use-2025-11-24"`

  - `"mcp-tunnels-2026-06-22"`

  - `"structured-outputs-2025-11-13"`

  - `"task-budgets-2026-03-13"`

  - `"thinking-display-updates-2026-08-18"`

  - `"mid-conversation-output-config-2026-07-01"`

  - `"thinking-binding-controls-2026-08-01"`

  - `"mid-conversation-system-clear-at-2026-08-21"`

  - `"compact-2026-09-04"`

  - `"inline-tools-2026-09-15"`

  - `"mcp-client-2026-09-15"`

  - `"ce-plugins-2026-09-01"`

  - `"spend-limit-reads-2026-09-26"`

  - `"telemetry-destinations-2026-08-11"`

  - `"webhooks-2026-10-07"`

  - `"admin-user-sign-out-2026-10-08"`

  - `"message-threads-2026-08-12"`

  - `"analytics-usage-cost-2026-08-24"`

  - `"experimental-claude-tag-2026-10-21"`

  - `"admin-ip-allowlist-2026-10-22"`

  - `"ce-claude-code-managed-settings-2026-10-06"`

  - `"ce-connectors-2026-09-16"`

  - `"ce-project-tags-2026-10-09"`

  - `"efs-2026-10-01"`

  - `"google-managed-data-controls-2026-09-01"`

  - `"mcp-client-2026-11-21"`

  - `"platform-efs-attestation-2026-11-05"`

  - `"resumption-2026-10-08"`

  - `"thinking-display-titles-2026-12-01"`

  - `"user-profiles-billing-2026-10-01"`

#### Returns

- `BetaFederationRule object`

  Authorization rule binding an external OIDC identity to Anthropic.

  Evaluates the match conditions and mints an OAuth access token for the
  resolved target, scoped to a single workspace where the rule is enabled
  (chosen by the caller at exchange time when the rule is enabled for more
  than one). For rules enabled via `workspace_ids` or
  `applies_to_all_workspaces`, the target service account must be a member
  of that workspace (it is implicitly a member of the default workspace);
  rules carrying only the legacy `workspace_id` binding do not enforce
  this.

  - `type: "federation_rule"`

    default: federation_rule

  - `id: string`

    Tagged ID of the federation rule.

  - `applies_to_all_workspaces: boolean`

    When true, this rule is enabled for every workspace in the org (including ones created after the rule). `workspace_ids` is ignored at exchange time.

  - `archived_at: string or null`

    If set, this rule is archived and rejects token exchange.

    format: date-time

  - `archived_by_actor_id: string or null`

    Tagged ID (`user_`/`svac_`) of the actor that archived this rule.

  - `attributes: map[string] or null`

    CEL expressions extracting named values from claims. Not yet supported; always null.

  - `created_at: string`

    When this rule was created.

    format: date-time

  - `created_by_actor_id: string or null`

    Tagged ID (`user_`/`svac_`) of the actor that created this rule.

  - `description: string or null`

    Optional free-text description.

  - `issuer_id: string`

    Tagged ID of the issuer whose tokens this rule accepts.

  - `issuer_name: string or null`

    Issuer's display name at read time.

  - `match: BetaFederationRuleMatch`

    Conditions the verified JWT must satisfy for this rule to apply. All populated matcher fields must pass.

    - `audience: optional string or null`

      Exact match against the `aud` claim (any element if array). When omitted, the JWT's `aud` must still equal Anthropic's expected audience for the issuer; setting this field overrides that default.

      maxLength: 1024

    - `claims: optional map[string] or null`

      Exact-match `{claim: value}` pairs against top-level claims. Only string-valued claims can be matched; use `condition` for non-string claims.

    - `condition: optional string or null`

      CEL expression over claims for logic the structural fields can't express. Must evaluate to a boolean and may reference only the `claims` variable; a constant-true expression (such as `true`) is rejected with 400.

      maxLength: 4096

    - `subject_prefix: optional string or null`

      Match the verified JWT `sub` claim. Exact match unless the value ends with `*`, in which case it is a prefix match. Example: `repo:my-org/my-repo:ref:refs/heads/main`.

      maxLength: 1024

  - `name: string`

    Admin-chosen slug identifier.

  - `oauth_scope: string`

    Space-separated OAuth scopes granted on the minted token.

  - `target: BetaServiceAccountTarget`

    What this rule targets. Check `type` before reading the other fields. Tokens minted via a rule whose target `type` is `service_account` act as that service account.

    - `type: "service_account"`

    - `service_account_id: string`

      Tagged ID of the service account to mint tokens for.

    - `service_account_name: optional string or null`

      Service account's display name at read time. Ignored on writes.

  - `token_lifetime_seconds: number`

    Lifetime in seconds of access tokens minted via this rule. Minted tokens are capped at `max(60, min(this value, 2 × remaining assertion validity))` seconds.

  - `updated_at: string`

    When this rule was last updated.

    format: date-time

  - `updated_by_actor_id: string or null`

    Tagged ID (`user_`/`svac_`) of the actor that last updated this rule.

  - `workspace_id: string or null`

    Legacy single-workspace binding. Prefer `workspace_ids` and the `/federation_rules/{federation_rule_id}/workspaces` sub-resource for managing workspace enablement.

  - `workspace_ids: array of string`

    Tagged IDs of the workspaces this rule is enabled for. May be empty for older rules that only carry the legacy `workspace_id` binding. Ignored at exchange time when `applies_to_all_workspaces` is true (the list may still be non-empty).

#### Errors

Any method can also return the general [HTTP errors](https://platform.claude.com/docs/en/api/errors?sdk=http).

Each code below is the value of `error.details.error_code` in the response body.

- `sandbox_egress_restricted` (HTTP status 403)

  The request came from a Claude sandbox with restricted network access, which is not allowed to make this request. Send it from outside the sandbox, or from a sandbox with unrestricted network access.

#### Example

```bash
curl https://api.anthropic.com/v1/organizations/federation_rules/$FEDERATION_RULE_ID/archive \
    -X POST \
    -H 'Content-Length: 0' \
    -H 'anthropic-version: 2026-10-21' \
    -H "Authorization: Bearer $ANTHROPIC_API_KEY"
```

##### Response (200)

```json
{
  "id": "fdrl_01SDCCSbTxrXDpWc1phhtcfK",
  "applies_to_all_workspaces": true,
  "archived_at": "2019-12-27T18:11:19.117Z",
  "archived_by_actor_id": "archived_by_actor_id",
  "attributes": {
    "foo": "string"
  },
  "created_at": "2024-10-30T23:58:27.427722Z",
  "created_by_actor_id": "created_by_actor_id",
  "description": "description",
  "issuer_id": "issuer_id",
  "issuer_name": "issuer_name",
  "match": {
    "audience": "audience",
    "claims": {
      "foo": "string"
    },
    "condition": "condition",
    "subject_prefix": "subject_prefix"
  },
  "name": "prod-deploy-pipeline",
  "oauth_scope": "oauth_scope",
  "target": {
    "service_account_id": "svac_01SDCCSbTxrXDpWc1phhtcfK",
    "type": "service_account",
    "service_account_name": "service_account_name"
  },
  "token_lifetime_seconds": 0,
  "type": "federation_rule",
  "updated_at": "2024-10-30T23:58:27.427722Z",
  "updated_by_actor_id": "updated_by_actor_id",
  "workspace_id": "workspace_id",
  "workspace_ids": [
    "string"
  ]
}
```

## Organization › Federation › Rules › Workspaces

### Add Federation Rule Workspace

**POST** `/v1/organizations/federation_rules/{federation_rule_id}/workspaces`

**Requires an OAuth access token with the `org:admin` scope**, from `ant auth login --scope org:admin` or a workload identity federation rule; Admin API keys are not accepted. See [Manage WIF with the Admin API](https://platform.claude.com/docs/en/manage-claude/wif-admin-api?sdk=http).

Enable a federation rule for a workspace.

Idempotent; re-enabling returns the existing enablement. The rule and
workspace must both belong to your organization. Membership of the
rule's target service account in this workspace is not checked at
enablement: token exchange into this workspace is rejected unless the
target is a member (it is implicitly a member of the default workspace).
Archived rules are rejected with 400. With an OAuth token, you can
manage rules whose `oauth_scope` is `workspace:developer` or
`workspace:inference`. For other scopes, you may need a Console session. See
[Permissions and
constraints](https://platform.claude.com/docs/en/manage-claude/wif-admin-api?sdk=http#permissions-and-constraints).

#### Path parameters

- `federation_rule_id: string`

  ID of the federation rule.

#### Headers

- `"anthropic-version": optional string`

  The version of the Claude API you want to use.

  Read more about versioning and our version history [here](https://platform.claude.com/docs/en/api/versioning?sdk=http).

- `"anthropic-beta": optional array of AnthropicBeta`

  Optional header to specify the beta version(s) you want to use.

  - `string`

  - `"computer-use-2024-10-22"`

  - `"computer-use-2025-01-24"`

  - `"output-128k-2025-02-19"`

  - `"mcp-client-2025-04-04"`

  - `"mcp-client-2025-11-20"`

  - `"dev-full-thinking-2025-05-14"`

  - `"interleaved-thinking-2025-05-14"`

  - `"code-execution-2025-05-22"`

  - `"context-1m-2025-08-07"`

  - `"context-management-2025-06-27"`

  - `"model-context-window-exceeded-2025-08-26"`

  - `"fast-mode-2026-02-01"`

  - `"output-300k-2026-03-24"`

  - `"user-profiles-2026-03-24"`

  - `"user-profiles-2026-08-18"`

  - `"user-profiles-2026-09-04"`

  - `"advisor-tool-2026-03-01"`

  - `"managed-agents-2026-04-01"`

  - `"dreaming-2026-04-21"`

  - `"thinking-token-count-2026-05-13"`

  - `"server-side-fallback-2026-06-01"`

  - `"server-side-fallback-2026-07-01"`

  - `"fallback-credit-2026-06-01"`

  - `"fallback-credit-2026-07-01"`

  - `"agent-memory-2026-07-22"`

  - `"mid-conversation-tool-changes-2026-07-01"`

  - `"compact-2026-01-12"`

  - `"computer-use-2025-11-24"`

  - `"mcp-tunnels-2026-06-22"`

  - `"structured-outputs-2025-11-13"`

  - `"task-budgets-2026-03-13"`

  - `"thinking-display-updates-2026-08-18"`

  - `"mid-conversation-output-config-2026-07-01"`

  - `"thinking-binding-controls-2026-08-01"`

  - `"mid-conversation-system-clear-at-2026-08-21"`

  - `"compact-2026-09-04"`

  - `"inline-tools-2026-09-15"`

  - `"mcp-client-2026-09-15"`

  - `"ce-plugins-2026-09-01"`

  - `"spend-limit-reads-2026-09-26"`

  - `"telemetry-destinations-2026-08-11"`

  - `"webhooks-2026-10-07"`

  - `"admin-user-sign-out-2026-10-08"`

  - `"message-threads-2026-08-12"`

  - `"analytics-usage-cost-2026-08-24"`

  - `"experimental-claude-tag-2026-10-21"`

  - `"admin-ip-allowlist-2026-10-22"`

  - `"ce-claude-code-managed-settings-2026-10-06"`

  - `"ce-connectors-2026-09-16"`

  - `"ce-project-tags-2026-10-09"`

  - `"efs-2026-10-01"`

  - `"google-managed-data-controls-2026-09-01"`

  - `"mcp-client-2026-11-21"`

  - `"platform-efs-attestation-2026-11-05"`

  - `"resumption-2026-10-08"`

  - `"thinking-display-titles-2026-12-01"`

  - `"user-profiles-billing-2026-10-01"`

#### Body parameters

- `workspace_id: string`

  Tagged ID of the workspace to enable this rule for.

#### Returns

- `BetaFederationRuleWorkspace object`

  - `type: "federation_rule_workspace"`

    default: federation_rule_workspace

  - `created_at: string`

    When this workspace was enabled for the rule.

    format: date-time

  - `created_by_actor_id: string or null`

    Tagged ID (`user_...` or `svac_...`) of the actor that enabled this workspace for the rule, if known.

  - `federation_rule_id: string`

    Tagged ID of the federation rule.

  - `workspace_id: string`

    Tagged ID of the workspace this rule is enabled for.

  - `workspace_name: string or null`

    Workspace display name. Populated when listing; null in the enable response.

#### Errors

Any method can also return the general [HTTP errors](https://platform.claude.com/docs/en/api/errors?sdk=http).

Each code below is the value of `error.details.error_code` in the response body.

- `sandbox_egress_restricted` (HTTP status 403)

  The request came from a Claude sandbox with restricted network access, which is not allowed to make this request. Send it from outside the sandbox, or from a sandbox with unrestricted network access.

#### Example

```bash
curl https://api.anthropic.com/v1/organizations/federation_rules/$FEDERATION_RULE_ID/workspaces \
    -H 'Content-Type: application/json' \
    -H 'anthropic-version: 2026-10-21' \
    -H "Authorization: Bearer $ANTHROPIC_API_KEY" \
    -d '{
          "workspace_id": "wrkspc_01AbCdEfGhJkLmNpQrStUvWx"
        }'
```

##### Response (200)

```json
{
  "created_at": "2024-10-30T23:58:27.427722Z",
  "created_by_actor_id": "created_by_actor_id",
  "federation_rule_id": "federation_rule_id",
  "type": "federation_rule_workspace",
  "workspace_id": "workspace_id",
  "workspace_name": "workspace_name"
}
```

### List Federation Rule Workspaces

**GET** `/v1/organizations/federation_rules/{federation_rule_id}/workspaces`

**Requires an OAuth access token with the `org:admin` scope**, from `ant auth login --scope org:admin` or a workload identity federation rule; Admin API keys are not accepted. See [Manage WIF with the Admin API](https://platform.claude.com/docs/en/manage-claude/wif-admin-api?sdk=http).

List workspaces where this federation rule is enabled.

Returns all workspace enablements in a single response; the `limit` and
`page` parameters are accepted but have no effect, and `next_page` is
always `null`. Returns explicit per-workspace enablements only; for
rules with `applies_to_all_workspaces` or a legacy single
`workspace_id`, check those fields on the rule itself.

#### Path parameters

- `federation_rule_id: string`

  ID of the federation rule.

#### Query parameters

- `limit: optional number`

  Number of results per page.

  default: 20, minimum: 1, maximum: 100

- `page: optional string`

  Opaque cursor from a previous response's `next_page`.

#### Headers

- `"anthropic-version": optional string`

  The version of the Claude API you want to use.

  Read more about versioning and our version history [here](https://platform.claude.com/docs/en/api/versioning?sdk=http).

- `"anthropic-beta": optional array of AnthropicBeta`

  Optional header to specify the beta version(s) you want to use.

  - `string`

  - `"computer-use-2024-10-22"`

  - `"computer-use-2025-01-24"`

  - `"output-128k-2025-02-19"`

  - `"mcp-client-2025-04-04"`

  - `"mcp-client-2025-11-20"`

  - `"dev-full-thinking-2025-05-14"`

  - `"interleaved-thinking-2025-05-14"`

  - `"code-execution-2025-05-22"`

  - `"context-1m-2025-08-07"`

  - `"context-management-2025-06-27"`

  - `"model-context-window-exceeded-2025-08-26"`

  - `"fast-mode-2026-02-01"`

  - `"output-300k-2026-03-24"`

  - `"user-profiles-2026-03-24"`

  - `"user-profiles-2026-08-18"`

  - `"user-profiles-2026-09-04"`

  - `"advisor-tool-2026-03-01"`

  - `"managed-agents-2026-04-01"`

  - `"dreaming-2026-04-21"`

  - `"thinking-token-count-2026-05-13"`

  - `"server-side-fallback-2026-06-01"`

  - `"server-side-fallback-2026-07-01"`

  - `"fallback-credit-2026-06-01"`

  - `"fallback-credit-2026-07-01"`

  - `"agent-memory-2026-07-22"`

  - `"mid-conversation-tool-changes-2026-07-01"`

  - `"compact-2026-01-12"`

  - `"computer-use-2025-11-24"`

  - `"mcp-tunnels-2026-06-22"`

  - `"structured-outputs-2025-11-13"`

  - `"task-budgets-2026-03-13"`

  - `"thinking-display-updates-2026-08-18"`

  - `"mid-conversation-output-config-2026-07-01"`

  - `"thinking-binding-controls-2026-08-01"`

  - `"mid-conversation-system-clear-at-2026-08-21"`

  - `"compact-2026-09-04"`

  - `"inline-tools-2026-09-15"`

  - `"mcp-client-2026-09-15"`

  - `"ce-plugins-2026-09-01"`

  - `"spend-limit-reads-2026-09-26"`

  - `"telemetry-destinations-2026-08-11"`

  - `"webhooks-2026-10-07"`

  - `"admin-user-sign-out-2026-10-08"`

  - `"message-threads-2026-08-12"`

  - `"analytics-usage-cost-2026-08-24"`

  - `"experimental-claude-tag-2026-10-21"`

  - `"admin-ip-allowlist-2026-10-22"`

  - `"ce-claude-code-managed-settings-2026-10-06"`

  - `"ce-connectors-2026-09-16"`

  - `"ce-project-tags-2026-10-09"`

  - `"efs-2026-10-01"`

  - `"google-managed-data-controls-2026-09-01"`

  - `"mcp-client-2026-11-21"`

  - `"platform-efs-attestation-2026-11-05"`

  - `"resumption-2026-10-08"`

  - `"thinking-display-titles-2026-12-01"`

  - `"user-profiles-billing-2026-10-01"`

#### Returns

- `data: array of BetaFederationRuleWorkspace`

  - `type: "federation_rule_workspace"`

    default: federation_rule_workspace

  - `created_at: string`

    When this workspace was enabled for the rule.

    format: date-time

  - `created_by_actor_id: string or null`

    Tagged ID (`user_...` or `svac_...`) of the actor that enabled this workspace for the rule, if known.

  - `federation_rule_id: string`

    Tagged ID of the federation rule.

  - `workspace_id: string`

    Tagged ID of the workspace this rule is enabled for.

  - `workspace_name: string or null`

    Workspace display name. Populated when listing; null in the enable response.

- `next_page: string or null`

  Opaque cursor for the next page; null when there are no more results.

#### Example

```bash
curl https://api.anthropic.com/v1/organizations/federation_rules/$FEDERATION_RULE_ID/workspaces \
    -H 'anthropic-version: 2026-10-21' \
    -H "Authorization: Bearer $ANTHROPIC_API_KEY"
```

##### Response (200)

```json
{
  "data": [
    {
      "created_at": "2024-10-30T23:58:27.427722Z",
      "created_by_actor_id": "created_by_actor_id",
      "federation_rule_id": "federation_rule_id",
      "type": "federation_rule_workspace",
      "workspace_id": "workspace_id",
      "workspace_name": "workspace_name"
    }
  ],
  "next_page": "next_page"
}
```

### Remove Federation Rule Workspace

**DELETE** `/v1/organizations/federation_rules/{federation_rule_id}/workspaces/{workspace_id}`

**Requires an OAuth access token with the `org:admin` scope**, from `ant auth login --scope org:admin` or a workload identity federation rule; Admin API keys are not accepted. See [Manage WIF with the Admin API](https://platform.claude.com/docs/en/manage-claude/wif-admin-api?sdk=http).

Disable a federation rule for a workspace.

Idempotent; succeeds even if the enablement was already removed. With an
OAuth token, you can manage rules whose `oauth_scope` is
`workspace:developer` or `workspace:inference`. For other scopes, you may
need a Console session. See [Permissions and
constraints](https://platform.claude.com/docs/en/manage-claude/wif-admin-api?sdk=http#permissions-and-constraints).

#### Path parameters

- `federation_rule_id: string`

  ID of the federation rule.

- `workspace_id: string`

  ID of the workspace to disable for.

#### Headers

- `"anthropic-version": optional string`

  The version of the Claude API you want to use.

  Read more about versioning and our version history [here](https://platform.claude.com/docs/en/api/versioning?sdk=http).

- `"anthropic-beta": optional array of AnthropicBeta`

  Optional header to specify the beta version(s) you want to use.

  - `string`

  - `"computer-use-2024-10-22"`

  - `"computer-use-2025-01-24"`

  - `"output-128k-2025-02-19"`

  - `"mcp-client-2025-04-04"`

  - `"mcp-client-2025-11-20"`

  - `"dev-full-thinking-2025-05-14"`

  - `"interleaved-thinking-2025-05-14"`

  - `"code-execution-2025-05-22"`

  - `"context-1m-2025-08-07"`

  - `"context-management-2025-06-27"`

  - `"model-context-window-exceeded-2025-08-26"`

  - `"fast-mode-2026-02-01"`

  - `"output-300k-2026-03-24"`

  - `"user-profiles-2026-03-24"`

  - `"user-profiles-2026-08-18"`

  - `"user-profiles-2026-09-04"`

  - `"advisor-tool-2026-03-01"`

  - `"managed-agents-2026-04-01"`

  - `"dreaming-2026-04-21"`

  - `"thinking-token-count-2026-05-13"`

  - `"server-side-fallback-2026-06-01"`

  - `"server-side-fallback-2026-07-01"`

  - `"fallback-credit-2026-06-01"`

  - `"fallback-credit-2026-07-01"`

  - `"agent-memory-2026-07-22"`

  - `"mid-conversation-tool-changes-2026-07-01"`

  - `"compact-2026-01-12"`

  - `"computer-use-2025-11-24"`

  - `"mcp-tunnels-2026-06-22"`

  - `"structured-outputs-2025-11-13"`

  - `"task-budgets-2026-03-13"`

  - `"thinking-display-updates-2026-08-18"`

  - `"mid-conversation-output-config-2026-07-01"`

  - `"thinking-binding-controls-2026-08-01"`

  - `"mid-conversation-system-clear-at-2026-08-21"`

  - `"compact-2026-09-04"`

  - `"inline-tools-2026-09-15"`

  - `"mcp-client-2026-09-15"`

  - `"ce-plugins-2026-09-01"`

  - `"spend-limit-reads-2026-09-26"`

  - `"telemetry-destinations-2026-08-11"`

  - `"webhooks-2026-10-07"`

  - `"admin-user-sign-out-2026-10-08"`

  - `"message-threads-2026-08-12"`

  - `"analytics-usage-cost-2026-08-24"`

  - `"experimental-claude-tag-2026-10-21"`

  - `"admin-ip-allowlist-2026-10-22"`

  - `"ce-claude-code-managed-settings-2026-10-06"`

  - `"ce-connectors-2026-09-16"`

  - `"ce-project-tags-2026-10-09"`

  - `"efs-2026-10-01"`

  - `"google-managed-data-controls-2026-09-01"`

  - `"mcp-client-2026-11-21"`

  - `"platform-efs-attestation-2026-11-05"`

  - `"resumption-2026-10-08"`

  - `"thinking-display-titles-2026-12-01"`

  - `"user-profiles-billing-2026-10-01"`

#### Returns

- `type: "federation_rule_workspace_deleted"`

  default: federation_rule_workspace_deleted

- `federation_rule_id: string`

  Tagged ID of the federation rule.

- `workspace_id: string`

  Tagged ID of the workspace named in the delete request. Removal is idempotent.

#### Errors

Any method can also return the general [HTTP errors](https://platform.claude.com/docs/en/api/errors?sdk=http).

Each code below is the value of `error.details.error_code` in the response body.

- `sandbox_egress_restricted` (HTTP status 403)

  The request came from a Claude sandbox with restricted network access, which is not allowed to make this request. Send it from outside the sandbox, or from a sandbox with unrestricted network access.

#### Example

```bash
curl https://api.anthropic.com/v1/organizations/federation_rules/$FEDERATION_RULE_ID/workspaces/$WORKSPACE_ID \
    -X DELETE \
    -H 'anthropic-version: 2026-10-21' \
    -H "Authorization: Bearer $ANTHROPIC_API_KEY"
```

##### Response (200)

```json
{
  "federation_rule_id": "federation_rule_id",
  "type": "federation_rule_workspace_deleted",
  "workspace_id": "workspace_id"
}
```

## Organization › Invites

### Create Invite

**POST** `/v1/organizations/invites`

Invite a user to join the organization by email.

On plans that draw members from a finite pool of purchased seats, the invite automatically consumes a seat from the lowest tier with availability; there is no seat-tier parameter. When no seat is free the request fails with a 400 error rather than purchasing a seat.

#### Headers

- `"anthropic-version": optional string`

  The version of the Claude API you want to use.

  Read more about versioning and our version history [here](https://platform.claude.com/docs/en/api/versioning?sdk=http).

#### Body parameters

- `email: string`

  Email of the User.

  format: email

- `role: "billing" or "claude_code_user" or "developer" or 2 more`

  Role for the invited User.

  The accepted values depend on the organization type. Console and API organizations accept `user`, `developer`, `billing`, and `claude_code_user`; `admin` cannot be assigned through the API. Claude Enterprise organizations accept `user` and `managed`; inviting with the `managed` role requires the `write:rbac_groups` scope in addition to `write:members`.

  - `"billing"`

  - `"claude_code_user"`

  - `"developer"`

  - `"managed"`

  - `"user"`

- `rbac_group_ids: optional array of string`

  RBAC group IDs to assign to the User when the Invite is accepted. A non-empty array is accepted only for a Claude Enterprise organization with RBAC groups, and requires the key to carry the `write:rbac_groups` scope.

  maxItems: 100

#### Returns

- `BetaOrganizationInvite object`

  - `type: "invite"`

    Object type.

    For Invites, this is always `"invite"`.

    default: invite

  - `id: string`

    ID of the Invite.

  - `accepted_at: string or null`

    RFC 3339 datetime string indicating when the Invite was accepted, or null.

    format: date-time

  - `created_by: BetaOrganizationInviteActor or null`

    Who sent the Invite: a User, a service account, an API key or Anthropic. Null if the sender isn't recorded.

    - `BetaOrganizationInviteUserActor object`

      - `type: "user_actor"`

        Actor type. Always `"user_actor"` for a User.

        default: user_actor

      - `user_id: string`

        ID of the User who sent the Invite.

    - `BetaOrganizationInviteServiceAccountActor object`

      - `type: "service_account_actor"`

        Actor type. Always `"service_account_actor"` for a service account.

        default: service_account_actor

      - `service_account_id: string`

        ID of the service account that sent the Invite.

    - `BetaOrganizationInviteAdminAPIKeyActor object`

      - `type: "admin_api_key_actor"`

        Actor type. Always `"admin_api_key_actor"` for an Admin API key.

        default: admin_api_key_actor

      - `admin_api_key_id: string`

        ID of the Admin API key that sent the Invite.

    - `BetaOrganizationInviteAPIActor object`

      - `type: "api_actor"`

        Actor type. Always `"api_actor"` for an API key.

        default: api_actor

      - `api_key_id: string`

        ID of the API key that sent the Invite.

    - `BetaOrganizationInviteAnthropicActor object`

      - `type: "anthropic_actor"`

        Actor type. Always `"anthropic_actor"` for Anthropic staff.

        default: anthropic_actor

      - `email_address: unknown or null`

        Always null. Anthropic staff aren't named.

  - `email: string`

    Email of the User being invited.

  - `expires_at: string`

    RFC 3339 datetime string indicating when the Invite expires.

    format: date-time

  - `invited_at: string`

    RFC 3339 datetime string indicating when the Invite was created.

    format: date-time

  - `rbac_group_ids: array of string`

    RBAC group IDs recorded on the Invite (Claude Enterprise organizations), to be assigned to the User when the Invite is accepted. `[]` when none.

  - `role: BetaOrganizationRole`

    Organization role of the User.

    - `"admin"`

    - `"billing"`

    - `"claude_code_user"`

    - `"developer"`

    - `"managed"`

    - `"membership_admin"`

    - `"owner"`

    - `"primary_owner"`

    - `"user"`

  - `status: "accepted" or "deleted" or "expired" or "pending"`

    Status of the Invite.

    - `"accepted"`

    - `"deleted"`

    - `"expired"`

    - `"pending"`

#### Errors

Any method can also return the general [HTTP errors](https://platform.claude.com/docs/en/api/errors?sdk=http).

Each code below is the value of `error.details.error_code` in the response body.

- `already_member` (HTTP status 400)

  The email address already belongs to a user in the organization. The message names the user.

- `cannot_invite_emails_with_unverified_domains` (HTTP status 400)

  The email address's domain is not one of the verified domains of the organization's parent organization.

- `email_domain_not_allowed` (HTTP status 400)

  The organization restricts invites to an allowed list of email domains, and the list is empty or does not include the email address's domain.

- `invite_already_exists` (HTTP status 400)

  A pending invite already exists for the email address. The message names the invite.

- `org_member_limit_exceeded` (HTTP status 400)

  The organization has reached the member limit that Anthropic set for it. Pending invites count toward the limit.

- `rbac_group_grants_owner_access` (HTTP status 400)

  A role attached to an RBAC Group in the request grants owner access, so this API does not add members to that group (directly or through an invite), remove its members, or delete it. Make the change in the organization's admin settings in Claude.

- `rbac_group_owner_access_unconfirmed` (HTTP status 400)

  The API could not finish checking whether an RBAC Group in the request grants owner access, so it made no change. Retrying the same request will not help. Make the change in the organization's admin settings in Claude.

- `sandbox_egress_restricted` (HTTP status 403)

  The request came from a Claude sandbox with restricted network access, which is not allowed to make this request. Send it from outside the sandbox, or from a sandbox with unrestricted network access.

#### Example

```bash
curl https://api.anthropic.com/v1/organizations/invites \
    -H 'Content-Type: application/json' \
    -H 'anthropic-version: 2026-10-21' \
    -H "Authorization: Bearer $ANTHROPIC_API_KEY" \
    -d '{
          "email": "user@example.com",
          "role": "user"
        }'
```

##### Response (200)

```json
{
  "id": "invite_015gWxCN9Hfg2QhZwTK7Mdeu",
  "accepted_at": "2019-12-27T18:11:19.117Z",
  "created_by": {
    "type": "user_actor",
    "user_id": "user_01WxYzAbCdEfGhJkMnPqRsTu"
  },
  "email": "user@example.com",
  "expires_at": "2024-11-20T23:58:27.427722Z",
  "invited_at": "2024-10-30T23:58:27.427722Z",
  "rbac_group_ids": [
    "string"
  ],
  "role": "admin",
  "status": "pending",
  "type": "invite"
}
```

### List Invites

**GET** `/v1/organizations/invites`

List the organization's invites.

#### Query parameters

- `after_id: optional string`

  ID of the object to use as a cursor for pagination. When provided, returns the page of results immediately after this object.

- `before_id: optional string`

  ID of the object to use as a cursor for pagination. When provided, returns the page of results immediately before this object.

- `email: optional string`

  Filter by the email address the Invite was sent to. Matches the same way as the Users list's `email` filter (normalized, case-insensitive).

  format: email

- `limit: optional number`

  Number of items to return per page.

  Defaults to `20`. Ranges from `1` to `1000`.

  default: 20, minimum: 1, maximum: 1000

- `"roles[]": optional array of string`

  Filter to items whose `role` equals one of the supplied values. Repeatable; values are OR'ed together.

  Accepted values depend on the organization type: Console and API organizations accept `user`, `developer`, `billing`, `admin`, and `claude_code_user`; Claude Enterprise organizations accept `user`, `owner`, `primary_owner`, `membership_admin`, and `managed`.

- `"statuses[]": optional array of "accepted" or "expired" or "pending"`

  Filter by Invite status. Repeatable; values are OR'ed together. Omit to return `pending`, `accepted`, and `expired` Invites alike.

  - `"accepted"`

  - `"expired"`

  - `"pending"`

#### Headers

- `"anthropic-version": optional string`

  The version of the Claude API you want to use.

  Read more about versioning and our version history [here](https://platform.claude.com/docs/en/api/versioning?sdk=http).

#### Returns

- `data: array of BetaOrganizationInvite`

  - `type: "invite"`

    Object type.

    For Invites, this is always `"invite"`.

    default: invite

  - `id: string`

    ID of the Invite.

  - `accepted_at: string or null`

    RFC 3339 datetime string indicating when the Invite was accepted, or null.

    format: date-time

  - `created_by: BetaOrganizationInviteActor or null`

    Who sent the Invite: a User, a service account, an API key or Anthropic. Null if the sender isn't recorded.

    - `BetaOrganizationInviteUserActor object`

      - `type: "user_actor"`

        Actor type. Always `"user_actor"` for a User.

        default: user_actor

      - `user_id: string`

        ID of the User who sent the Invite.

    - `BetaOrganizationInviteServiceAccountActor object`

      - `type: "service_account_actor"`

        Actor type. Always `"service_account_actor"` for a service account.

        default: service_account_actor

      - `service_account_id: string`

        ID of the service account that sent the Invite.

    - `BetaOrganizationInviteAdminAPIKeyActor object`

      - `type: "admin_api_key_actor"`

        Actor type. Always `"admin_api_key_actor"` for an Admin API key.

        default: admin_api_key_actor

      - `admin_api_key_id: string`

        ID of the Admin API key that sent the Invite.

    - `BetaOrganizationInviteAPIActor object`

      - `type: "api_actor"`

        Actor type. Always `"api_actor"` for an API key.

        default: api_actor

      - `api_key_id: string`

        ID of the API key that sent the Invite.

    - `BetaOrganizationInviteAnthropicActor object`

      - `type: "anthropic_actor"`

        Actor type. Always `"anthropic_actor"` for Anthropic staff.

        default: anthropic_actor

      - `email_address: unknown or null`

        Always null. Anthropic staff aren't named.

  - `email: string`

    Email of the User being invited.

  - `expires_at: string`

    RFC 3339 datetime string indicating when the Invite expires.

    format: date-time

  - `invited_at: string`

    RFC 3339 datetime string indicating when the Invite was created.

    format: date-time

  - `rbac_group_ids: array of string`

    RBAC group IDs recorded on the Invite (Claude Enterprise organizations), to be assigned to the User when the Invite is accepted. `[]` when none.

  - `role: BetaOrganizationRole`

    Organization role of the User.

    - `"admin"`

    - `"billing"`

    - `"claude_code_user"`

    - `"developer"`

    - `"managed"`

    - `"membership_admin"`

    - `"owner"`

    - `"primary_owner"`

    - `"user"`

  - `status: "accepted" or "deleted" or "expired" or "pending"`

    Status of the Invite.

    - `"accepted"`

    - `"deleted"`

    - `"expired"`

    - `"pending"`

- `first_id: string or null`

  First ID in the `data` list. Can be used as the `before_id` for the previous page.

- `has_more: boolean`

  Indicates if there are more results in the requested page direction.

- `last_id: string or null`

  Last ID in the `data` list. Can be used as the `after_id` for the next page.

#### Example

```bash
curl https://api.anthropic.com/v1/organizations/invites \
    -H 'anthropic-version: 2026-10-21' \
    -H "Authorization: Bearer $ANTHROPIC_API_KEY"
```

##### Response (200)

```json
{
  "data": [
    {
      "id": "invite_015gWxCN9Hfg2QhZwTK7Mdeu",
      "accepted_at": "2019-12-27T18:11:19.117Z",
      "created_by": {
        "type": "user_actor",
        "user_id": "user_01WxYzAbCdEfGhJkMnPqRsTu"
      },
      "email": "user@example.com",
      "expires_at": "2024-11-20T23:58:27.427722Z",
      "invited_at": "2024-10-30T23:58:27.427722Z",
      "rbac_group_ids": [
        "string"
      ],
      "role": "admin",
      "status": "pending",
      "type": "invite"
    }
  ],
  "first_id": "first_id",
  "has_more": true,
  "last_id": "last_id"
}
```

### Get Invite

**GET** `/v1/organizations/invites/{invite_id}`

Retrieve an invite by ID.

#### Path parameters

- `invite_id: string`

  ID of the Invite.

#### Headers

- `"anthropic-version": optional string`

  The version of the Claude API you want to use.

  Read more about versioning and our version history [here](https://platform.claude.com/docs/en/api/versioning?sdk=http).

#### Returns

- `BetaOrganizationInvite object`

  - `type: "invite"`

    Object type.

    For Invites, this is always `"invite"`.

    default: invite

  - `id: string`

    ID of the Invite.

  - `accepted_at: string or null`

    RFC 3339 datetime string indicating when the Invite was accepted, or null.

    format: date-time

  - `created_by: BetaOrganizationInviteActor or null`

    Who sent the Invite: a User, a service account, an API key or Anthropic. Null if the sender isn't recorded.

    - `BetaOrganizationInviteUserActor object`

      - `type: "user_actor"`

        Actor type. Always `"user_actor"` for a User.

        default: user_actor

      - `user_id: string`

        ID of the User who sent the Invite.

    - `BetaOrganizationInviteServiceAccountActor object`

      - `type: "service_account_actor"`

        Actor type. Always `"service_account_actor"` for a service account.

        default: service_account_actor

      - `service_account_id: string`

        ID of the service account that sent the Invite.

    - `BetaOrganizationInviteAdminAPIKeyActor object`

      - `type: "admin_api_key_actor"`

        Actor type. Always `"admin_api_key_actor"` for an Admin API key.

        default: admin_api_key_actor

      - `admin_api_key_id: string`

        ID of the Admin API key that sent the Invite.

    - `BetaOrganizationInviteAPIActor object`

      - `type: "api_actor"`

        Actor type. Always `"api_actor"` for an API key.

        default: api_actor

      - `api_key_id: string`

        ID of the API key that sent the Invite.

    - `BetaOrganizationInviteAnthropicActor object`

      - `type: "anthropic_actor"`

        Actor type. Always `"anthropic_actor"` for Anthropic staff.

        default: anthropic_actor

      - `email_address: unknown or null`

        Always null. Anthropic staff aren't named.

  - `email: string`

    Email of the User being invited.

  - `expires_at: string`

    RFC 3339 datetime string indicating when the Invite expires.

    format: date-time

  - `invited_at: string`

    RFC 3339 datetime string indicating when the Invite was created.

    format: date-time

  - `rbac_group_ids: array of string`

    RBAC group IDs recorded on the Invite (Claude Enterprise organizations), to be assigned to the User when the Invite is accepted. `[]` when none.

  - `role: BetaOrganizationRole`

    Organization role of the User.

    - `"admin"`

    - `"billing"`

    - `"claude_code_user"`

    - `"developer"`

    - `"managed"`

    - `"membership_admin"`

    - `"owner"`

    - `"primary_owner"`

    - `"user"`

  - `status: "accepted" or "deleted" or "expired" or "pending"`

    Status of the Invite.

    - `"accepted"`

    - `"deleted"`

    - `"expired"`

    - `"pending"`

#### Example

```bash
curl https://api.anthropic.com/v1/organizations/invites/$INVITE_ID \
    -H 'anthropic-version: 2026-10-21' \
    -H "Authorization: Bearer $ANTHROPIC_API_KEY"
```

##### Response (200)

```json
{
  "id": "invite_015gWxCN9Hfg2QhZwTK7Mdeu",
  "accepted_at": "2019-12-27T18:11:19.117Z",
  "created_by": {
    "type": "user_actor",
    "user_id": "user_01WxYzAbCdEfGhJkMnPqRsTu"
  },
  "email": "user@example.com",
  "expires_at": "2024-11-20T23:58:27.427722Z",
  "invited_at": "2024-10-30T23:58:27.427722Z",
  "rbac_group_ids": [
    "string"
  ],
  "role": "admin",
  "status": "pending",
  "type": "invite"
}
```

### Delete Invite

**DELETE** `/v1/organizations/invites/{invite_id}`

Delete a pending invite.

#### Path parameters

- `invite_id: string`

  ID of the Invite.

#### Headers

- `"anthropic-version": optional string`

  The version of the Claude API you want to use.

  Read more about versioning and our version history [here](https://platform.claude.com/docs/en/api/versioning?sdk=http).

#### Returns

- `type: "invite_deleted"`

  Deleted object type.

  For Invites, this is always `"invite_deleted"`.

  default: invite_deleted

- `invite_id: string`

  ID of the Invite.

- `id: string`

  **Deprecated**: Use `invite_id` instead; `id` always has the same value.

  ID of the Invite.

#### Errors

Any method can also return the general [HTTP errors](https://platform.claude.com/docs/en/api/errors?sdk=http).

Each code below is the value of `error.details.error_code` in the response body.

- `sandbox_egress_restricted` (HTTP status 403)

  The request came from a Claude sandbox with restricted network access, which is not allowed to make this request. Send it from outside the sandbox, or from a sandbox with unrestricted network access.

#### Example

```bash
curl https://api.anthropic.com/v1/organizations/invites/$INVITE_ID \
    -X DELETE \
    -H 'anthropic-version: 2026-10-21' \
    -H "Authorization: Bearer $ANTHROPIC_API_KEY"
```

##### Response (200)

```json
{
  "id": "invite_015gWxCN9Hfg2QhZwTK7Mdeu",
  "invite_id": "invite_015gWxCN9Hfg2QhZwTK7Mdeu",
  "type": "invite_deleted"
}
```

## Organization › Service Accounts

### Create Service Account

**POST** `/v1/organizations/service_accounts`

**Requires an OAuth access token with the `org:admin` scope**, from `ant auth login --scope org:admin` or a workload identity federation rule; Admin API keys are not accepted. See [Manage WIF with the Admin API](https://platform.claude.com/docs/en/manage-claude/wif-admin-api?sdk=http).

Create a service account.

A service account is a named workload identity that federation rules
target. `organization_role` is `developer` (default) or `admin`. A token
with `org:admin` scope can do only what the service account's roles allow.
To create an `admin`-role service account, you may need an interactive
credential (a user OAuth token or a Console session). See [Permissions and
constraints](https://platform.claude.com/docs/en/manage-claude/wif-admin-api?sdk=http#permissions-and-constraints).

#### Headers

- `"anthropic-version": optional string`

  The version of the Claude API you want to use.

  Read more about versioning and our version history [here](https://platform.claude.com/docs/en/api/versioning?sdk=http).

- `"anthropic-beta": optional array of AnthropicBeta`

  Optional header to specify the beta version(s) you want to use.

  - `string`

  - `"computer-use-2024-10-22"`

  - `"computer-use-2025-01-24"`

  - `"output-128k-2025-02-19"`

  - `"mcp-client-2025-04-04"`

  - `"mcp-client-2025-11-20"`

  - `"dev-full-thinking-2025-05-14"`

  - `"interleaved-thinking-2025-05-14"`

  - `"code-execution-2025-05-22"`

  - `"context-1m-2025-08-07"`

  - `"context-management-2025-06-27"`

  - `"model-context-window-exceeded-2025-08-26"`

  - `"fast-mode-2026-02-01"`

  - `"output-300k-2026-03-24"`

  - `"user-profiles-2026-03-24"`

  - `"user-profiles-2026-08-18"`

  - `"user-profiles-2026-09-04"`

  - `"advisor-tool-2026-03-01"`

  - `"managed-agents-2026-04-01"`

  - `"dreaming-2026-04-21"`

  - `"thinking-token-count-2026-05-13"`

  - `"server-side-fallback-2026-06-01"`

  - `"server-side-fallback-2026-07-01"`

  - `"fallback-credit-2026-06-01"`

  - `"fallback-credit-2026-07-01"`

  - `"agent-memory-2026-07-22"`

  - `"mid-conversation-tool-changes-2026-07-01"`

  - `"compact-2026-01-12"`

  - `"computer-use-2025-11-24"`

  - `"mcp-tunnels-2026-06-22"`

  - `"structured-outputs-2025-11-13"`

  - `"task-budgets-2026-03-13"`

  - `"thinking-display-updates-2026-08-18"`

  - `"mid-conversation-output-config-2026-07-01"`

  - `"thinking-binding-controls-2026-08-01"`

  - `"mid-conversation-system-clear-at-2026-08-21"`

  - `"compact-2026-09-04"`

  - `"inline-tools-2026-09-15"`

  - `"mcp-client-2026-09-15"`

  - `"ce-plugins-2026-09-01"`

  - `"spend-limit-reads-2026-09-26"`

  - `"telemetry-destinations-2026-08-11"`

  - `"webhooks-2026-10-07"`

  - `"admin-user-sign-out-2026-10-08"`

  - `"message-threads-2026-08-12"`

  - `"analytics-usage-cost-2026-08-24"`

  - `"experimental-claude-tag-2026-10-21"`

  - `"admin-ip-allowlist-2026-10-22"`

  - `"ce-claude-code-managed-settings-2026-10-06"`

  - `"ce-connectors-2026-09-16"`

  - `"ce-project-tags-2026-10-09"`

  - `"efs-2026-10-01"`

  - `"google-managed-data-controls-2026-09-01"`

  - `"mcp-client-2026-11-21"`

  - `"platform-efs-attestation-2026-11-05"`

  - `"resumption-2026-10-08"`

  - `"thinking-display-titles-2026-12-01"`

  - `"user-profiles-billing-2026-10-01"`

#### Body parameters

- `name: string`

  Slug identifier (lowercase, digits, hyphens). Unique within the organization; a duplicate name returns 409.

  minLength: 1, maxLength: 255

- `description: optional string or null`

  Optional free-text description.

  maxLength: 2000

- `organization_role: optional "admin" or "developer"`

  Org-level role. Defaults to `developer`.

  - `"admin"`

  - `"developer"`

#### Returns

- `BetaServiceAccount object`

  Named non-human identity within the caller's organization.

  A service account is a pure identity: name + org. Authorization lives on
  whatever references it (federation rules).

  - `type: "service_account"`

    default: service_account

  - `id: string`

    Tagged ID of the service account.

  - `archived_at: string or null`

    If set, this service account is archived.

    format: date-time

  - `archived_by_actor_id: string or null`

    Tagged ID (`user_`/`svac_`) of the actor that archived this service account.

  - `created_at: string`

    When this service account was created.

    format: date-time

  - `created_by_actor_id: string or null`

    Tagged ID (`user_`/`svac_`) of the actor that created this service account.

  - `description: string or null`

    Optional free-text description.

  - `name: string`

    Admin-chosen slug identifier.

  - `organization_role: "admin" or "developer"`

    Org-level role. A token with `org:admin` scope can do only what the service account's roles allow. Rules granting `org:admin` are managed in the Console.

    - `"admin"`

    - `"developer"`

  - `updated_at: string`

    When this service account was last updated.

    format: date-time

  - `updated_by_actor_id: string or null`

    Tagged ID (`user_`/`svac_`) of the actor that last updated this service account.

#### Errors

Any method can also return the general [HTTP errors](https://platform.claude.com/docs/en/api/errors?sdk=http).

Each code below is the value of `error.details.error_code` in the response body.

- `sandbox_egress_restricted` (HTTP status 403)

  The request came from a Claude sandbox with restricted network access, which is not allowed to make this request. Send it from outside the sandbox, or from a sandbox with unrestricted network access.

#### Example

```bash
curl https://api.anthropic.com/v1/organizations/service_accounts \
    -H 'Content-Type: application/json' \
    -H 'anthropic-version: 2026-10-21' \
    -H "Authorization: Bearer $ANTHROPIC_API_KEY" \
    -d '{
          "name": "ci-deploy-bot"
        }'
```

##### Response (200)

```json
{
  "id": "svac_01SDCCSbTxrXDpWc1phhtcfK",
  "archived_at": "2019-12-27T18:11:19.117Z",
  "archived_by_actor_id": "archived_by_actor_id",
  "created_at": "2024-10-30T23:58:27.427722Z",
  "created_by_actor_id": "created_by_actor_id",
  "description": "description",
  "name": "ci-deploy-bot",
  "organization_role": "admin",
  "type": "service_account",
  "updated_at": "2024-10-30T23:58:27.427722Z",
  "updated_by_actor_id": "updated_by_actor_id"
}
```

### List Service Accounts

**GET** `/v1/organizations/service_accounts`

**Requires an OAuth access token with the `org:admin` scope**, from `ant auth login --scope org:admin` or a workload identity federation rule; Admin API keys are not accepted. See [Manage WIF with the Admin API](https://platform.claude.com/docs/en/manage-claude/wif-admin-api?sdk=http).

List service accounts in the caller's organization.

Results are ordered by creation time, newest first. Use `limit` and the
`next_page` cursor to paginate; set `include_archived=true` to include
archived service accounts.

#### Query parameters

- `include_archived: optional boolean`

  Include archived resources. Defaults to false.

  default: false

- `limit: optional number`

  Number of results per page.

  default: 20, minimum: 1, maximum: 100

- `page: optional string`

  Opaque cursor from a previous response's `next_page`.

#### Headers

- `"anthropic-version": optional string`

  The version of the Claude API you want to use.

  Read more about versioning and our version history [here](https://platform.claude.com/docs/en/api/versioning?sdk=http).

- `"anthropic-beta": optional array of AnthropicBeta`

  Optional header to specify the beta version(s) you want to use.

  - `string`

  - `"computer-use-2024-10-22"`

  - `"computer-use-2025-01-24"`

  - `"output-128k-2025-02-19"`

  - `"mcp-client-2025-04-04"`

  - `"mcp-client-2025-11-20"`

  - `"dev-full-thinking-2025-05-14"`

  - `"interleaved-thinking-2025-05-14"`

  - `"code-execution-2025-05-22"`

  - `"context-1m-2025-08-07"`

  - `"context-management-2025-06-27"`

  - `"model-context-window-exceeded-2025-08-26"`

  - `"fast-mode-2026-02-01"`

  - `"output-300k-2026-03-24"`

  - `"user-profiles-2026-03-24"`

  - `"user-profiles-2026-08-18"`

  - `"user-profiles-2026-09-04"`

  - `"advisor-tool-2026-03-01"`

  - `"managed-agents-2026-04-01"`

  - `"dreaming-2026-04-21"`

  - `"thinking-token-count-2026-05-13"`

  - `"server-side-fallback-2026-06-01"`

  - `"server-side-fallback-2026-07-01"`

  - `"fallback-credit-2026-06-01"`

  - `"fallback-credit-2026-07-01"`

  - `"agent-memory-2026-07-22"`

  - `"mid-conversation-tool-changes-2026-07-01"`

  - `"compact-2026-01-12"`

  - `"computer-use-2025-11-24"`

  - `"mcp-tunnels-2026-06-22"`

  - `"structured-outputs-2025-11-13"`

  - `"task-budgets-2026-03-13"`

  - `"thinking-display-updates-2026-08-18"`

  - `"mid-conversation-output-config-2026-07-01"`

  - `"thinking-binding-controls-2026-08-01"`

  - `"mid-conversation-system-clear-at-2026-08-21"`

  - `"compact-2026-09-04"`

  - `"inline-tools-2026-09-15"`

  - `"mcp-client-2026-09-15"`

  - `"ce-plugins-2026-09-01"`

  - `"spend-limit-reads-2026-09-26"`

  - `"telemetry-destinations-2026-08-11"`

  - `"webhooks-2026-10-07"`

  - `"admin-user-sign-out-2026-10-08"`

  - `"message-threads-2026-08-12"`

  - `"analytics-usage-cost-2026-08-24"`

  - `"experimental-claude-tag-2026-10-21"`

  - `"admin-ip-allowlist-2026-10-22"`

  - `"ce-claude-code-managed-settings-2026-10-06"`

  - `"ce-connectors-2026-09-16"`

  - `"ce-project-tags-2026-10-09"`

  - `"efs-2026-10-01"`

  - `"google-managed-data-controls-2026-09-01"`

  - `"mcp-client-2026-11-21"`

  - `"platform-efs-attestation-2026-11-05"`

  - `"resumption-2026-10-08"`

  - `"thinking-display-titles-2026-12-01"`

  - `"user-profiles-billing-2026-10-01"`

#### Returns

- `data: array of BetaServiceAccount`

  - `type: "service_account"`

    default: service_account

  - `id: string`

    Tagged ID of the service account.

  - `archived_at: string or null`

    If set, this service account is archived.

    format: date-time

  - `archived_by_actor_id: string or null`

    Tagged ID (`user_`/`svac_`) of the actor that archived this service account.

  - `created_at: string`

    When this service account was created.

    format: date-time

  - `created_by_actor_id: string or null`

    Tagged ID (`user_`/`svac_`) of the actor that created this service account.

  - `description: string or null`

    Optional free-text description.

  - `name: string`

    Admin-chosen slug identifier.

  - `organization_role: "admin" or "developer"`

    Org-level role. A token with `org:admin` scope can do only what the service account's roles allow. Rules granting `org:admin` are managed in the Console.

    - `"admin"`

    - `"developer"`

  - `updated_at: string`

    When this service account was last updated.

    format: date-time

  - `updated_by_actor_id: string or null`

    Tagged ID (`user_`/`svac_`) of the actor that last updated this service account.

- `next_page: string or null`

  Opaque cursor for the next page, or null if no more results.

#### Example

```bash
curl https://api.anthropic.com/v1/organizations/service_accounts \
    -H 'anthropic-version: 2026-10-21' \
    -H "Authorization: Bearer $ANTHROPIC_API_KEY"
```

##### Response (200)

```json
{
  "data": [
    {
      "id": "svac_01SDCCSbTxrXDpWc1phhtcfK",
      "archived_at": "2019-12-27T18:11:19.117Z",
      "archived_by_actor_id": "archived_by_actor_id",
      "created_at": "2024-10-30T23:58:27.427722Z",
      "created_by_actor_id": "created_by_actor_id",
      "description": "description",
      "name": "ci-deploy-bot",
      "organization_role": "admin",
      "type": "service_account",
      "updated_at": "2024-10-30T23:58:27.427722Z",
      "updated_by_actor_id": "updated_by_actor_id"
    }
  ],
  "next_page": "next_page"
}
```

### Get Service Account

**GET** `/v1/organizations/service_accounts/{service_account_id}`

**Requires an OAuth access token with the `org:admin` scope**, from `ant auth login --scope org:admin` or a workload identity federation rule; Admin API keys are not accepted. See [Manage WIF with the Admin API](https://platform.claude.com/docs/en/manage-claude/wif-admin-api?sdk=http).

Retrieve a service account by its ID (`svac_...`).

#### Path parameters

- `service_account_id: string`

  ID of the service account.

#### Headers

- `"anthropic-version": optional string`

  The version of the Claude API you want to use.

  Read more about versioning and our version history [here](https://platform.claude.com/docs/en/api/versioning?sdk=http).

- `"anthropic-beta": optional array of AnthropicBeta`

  Optional header to specify the beta version(s) you want to use.

  - `string`

  - `"computer-use-2024-10-22"`

  - `"computer-use-2025-01-24"`

  - `"output-128k-2025-02-19"`

  - `"mcp-client-2025-04-04"`

  - `"mcp-client-2025-11-20"`

  - `"dev-full-thinking-2025-05-14"`

  - `"interleaved-thinking-2025-05-14"`

  - `"code-execution-2025-05-22"`

  - `"context-1m-2025-08-07"`

  - `"context-management-2025-06-27"`

  - `"model-context-window-exceeded-2025-08-26"`

  - `"fast-mode-2026-02-01"`

  - `"output-300k-2026-03-24"`

  - `"user-profiles-2026-03-24"`

  - `"user-profiles-2026-08-18"`

  - `"user-profiles-2026-09-04"`

  - `"advisor-tool-2026-03-01"`

  - `"managed-agents-2026-04-01"`

  - `"dreaming-2026-04-21"`

  - `"thinking-token-count-2026-05-13"`

  - `"server-side-fallback-2026-06-01"`

  - `"server-side-fallback-2026-07-01"`

  - `"fallback-credit-2026-06-01"`

  - `"fallback-credit-2026-07-01"`

  - `"agent-memory-2026-07-22"`

  - `"mid-conversation-tool-changes-2026-07-01"`

  - `"compact-2026-01-12"`

  - `"computer-use-2025-11-24"`

  - `"mcp-tunnels-2026-06-22"`

  - `"structured-outputs-2025-11-13"`

  - `"task-budgets-2026-03-13"`

  - `"thinking-display-updates-2026-08-18"`

  - `"mid-conversation-output-config-2026-07-01"`

  - `"thinking-binding-controls-2026-08-01"`

  - `"mid-conversation-system-clear-at-2026-08-21"`

  - `"compact-2026-09-04"`

  - `"inline-tools-2026-09-15"`

  - `"mcp-client-2026-09-15"`

  - `"ce-plugins-2026-09-01"`

  - `"spend-limit-reads-2026-09-26"`

  - `"telemetry-destinations-2026-08-11"`

  - `"webhooks-2026-10-07"`

  - `"admin-user-sign-out-2026-10-08"`

  - `"message-threads-2026-08-12"`

  - `"analytics-usage-cost-2026-08-24"`

  - `"experimental-claude-tag-2026-10-21"`

  - `"admin-ip-allowlist-2026-10-22"`

  - `"ce-claude-code-managed-settings-2026-10-06"`

  - `"ce-connectors-2026-09-16"`

  - `"ce-project-tags-2026-10-09"`

  - `"efs-2026-10-01"`

  - `"google-managed-data-controls-2026-09-01"`

  - `"mcp-client-2026-11-21"`

  - `"platform-efs-attestation-2026-11-05"`

  - `"resumption-2026-10-08"`

  - `"thinking-display-titles-2026-12-01"`

  - `"user-profiles-billing-2026-10-01"`

#### Returns

- `BetaServiceAccount object`

  Named non-human identity within the caller's organization.

  A service account is a pure identity: name + org. Authorization lives on
  whatever references it (federation rules).

  - `type: "service_account"`

    default: service_account

  - `id: string`

    Tagged ID of the service account.

  - `archived_at: string or null`

    If set, this service account is archived.

    format: date-time

  - `archived_by_actor_id: string or null`

    Tagged ID (`user_`/`svac_`) of the actor that archived this service account.

  - `created_at: string`

    When this service account was created.

    format: date-time

  - `created_by_actor_id: string or null`

    Tagged ID (`user_`/`svac_`) of the actor that created this service account.

  - `description: string or null`

    Optional free-text description.

  - `name: string`

    Admin-chosen slug identifier.

  - `organization_role: "admin" or "developer"`

    Org-level role. A token with `org:admin` scope can do only what the service account's roles allow. Rules granting `org:admin` are managed in the Console.

    - `"admin"`

    - `"developer"`

  - `updated_at: string`

    When this service account was last updated.

    format: date-time

  - `updated_by_actor_id: string or null`

    Tagged ID (`user_`/`svac_`) of the actor that last updated this service account.

#### Example

```bash
curl https://api.anthropic.com/v1/organizations/service_accounts/$SERVICE_ACCOUNT_ID \
    -H 'anthropic-version: 2026-10-21' \
    -H "Authorization: Bearer $ANTHROPIC_API_KEY"
```

##### Response (200)

```json
{
  "id": "svac_01SDCCSbTxrXDpWc1phhtcfK",
  "archived_at": "2019-12-27T18:11:19.117Z",
  "archived_by_actor_id": "archived_by_actor_id",
  "created_at": "2024-10-30T23:58:27.427722Z",
  "created_by_actor_id": "created_by_actor_id",
  "description": "description",
  "name": "ci-deploy-bot",
  "organization_role": "admin",
  "type": "service_account",
  "updated_at": "2024-10-30T23:58:27.427722Z",
  "updated_by_actor_id": "updated_by_actor_id"
}
```

### Update Service Account

**POST** `/v1/organizations/service_accounts/{service_account_id}`

**Requires an OAuth access token with the `org:admin` scope**, from `ant auth login --scope org:admin` or a workload identity federation rule; Admin API keys are not accepted. See [Manage WIF with the Admin API](https://platform.claude.com/docs/en/manage-claude/wif-admin-api?sdk=http).

Update a service account.

Only `description` and `organization_role` are mutable; `name` cannot be
changed. Archived service accounts cannot be updated; this returns 400.
To set `organization_role` to `admin` (even when unchanged), you may need an
interactive credential (a user OAuth token or a Console session). See
[Permissions and
constraints](https://platform.claude.com/docs/en/manage-claude/wif-admin-api?sdk=http#permissions-and-constraints).

#### Path parameters

- `service_account_id: string`

  ID of the service account to update.

#### Headers

- `"anthropic-version": optional string`

  The version of the Claude API you want to use.

  Read more about versioning and our version history [here](https://platform.claude.com/docs/en/api/versioning?sdk=http).

- `"anthropic-beta": optional array of AnthropicBeta`

  Optional header to specify the beta version(s) you want to use.

  - `string`

  - `"computer-use-2024-10-22"`

  - `"computer-use-2025-01-24"`

  - `"output-128k-2025-02-19"`

  - `"mcp-client-2025-04-04"`

  - `"mcp-client-2025-11-20"`

  - `"dev-full-thinking-2025-05-14"`

  - `"interleaved-thinking-2025-05-14"`

  - `"code-execution-2025-05-22"`

  - `"context-1m-2025-08-07"`

  - `"context-management-2025-06-27"`

  - `"model-context-window-exceeded-2025-08-26"`

  - `"fast-mode-2026-02-01"`

  - `"output-300k-2026-03-24"`

  - `"user-profiles-2026-03-24"`

  - `"user-profiles-2026-08-18"`

  - `"user-profiles-2026-09-04"`

  - `"advisor-tool-2026-03-01"`

  - `"managed-agents-2026-04-01"`

  - `"dreaming-2026-04-21"`

  - `"thinking-token-count-2026-05-13"`

  - `"server-side-fallback-2026-06-01"`

  - `"server-side-fallback-2026-07-01"`

  - `"fallback-credit-2026-06-01"`

  - `"fallback-credit-2026-07-01"`

  - `"agent-memory-2026-07-22"`

  - `"mid-conversation-tool-changes-2026-07-01"`

  - `"compact-2026-01-12"`

  - `"computer-use-2025-11-24"`

  - `"mcp-tunnels-2026-06-22"`

  - `"structured-outputs-2025-11-13"`

  - `"task-budgets-2026-03-13"`

  - `"thinking-display-updates-2026-08-18"`

  - `"mid-conversation-output-config-2026-07-01"`

  - `"thinking-binding-controls-2026-08-01"`

  - `"mid-conversation-system-clear-at-2026-08-21"`

  - `"compact-2026-09-04"`

  - `"inline-tools-2026-09-15"`

  - `"mcp-client-2026-09-15"`

  - `"ce-plugins-2026-09-01"`

  - `"spend-limit-reads-2026-09-26"`

  - `"telemetry-destinations-2026-08-11"`

  - `"webhooks-2026-10-07"`

  - `"admin-user-sign-out-2026-10-08"`

  - `"message-threads-2026-08-12"`

  - `"analytics-usage-cost-2026-08-24"`

  - `"experimental-claude-tag-2026-10-21"`

  - `"admin-ip-allowlist-2026-10-22"`

  - `"ce-claude-code-managed-settings-2026-10-06"`

  - `"ce-connectors-2026-09-16"`

  - `"ce-project-tags-2026-10-09"`

  - `"efs-2026-10-01"`

  - `"google-managed-data-controls-2026-09-01"`

  - `"mcp-client-2026-11-21"`

  - `"platform-efs-attestation-2026-11-05"`

  - `"resumption-2026-10-08"`

  - `"thinking-display-titles-2026-12-01"`

  - `"user-profiles-billing-2026-10-01"`

#### Body parameters

- `description: optional string or null`

  Replaces the description. Omit to leave unchanged; send `null` to clear (the field is stored as an empty string).

  maxLength: 2000

- `organization_role: optional "admin" or "developer" or null`

  Replaces the org-level role. Omit or send `null` to leave unchanged.

  - `"admin"`

  - `"developer"`

#### Returns

- `BetaServiceAccount object`

  Named non-human identity within the caller's organization.

  A service account is a pure identity: name + org. Authorization lives on
  whatever references it (federation rules).

  - `type: "service_account"`

    default: service_account

  - `id: string`

    Tagged ID of the service account.

  - `archived_at: string or null`

    If set, this service account is archived.

    format: date-time

  - `archived_by_actor_id: string or null`

    Tagged ID (`user_`/`svac_`) of the actor that archived this service account.

  - `created_at: string`

    When this service account was created.

    format: date-time

  - `created_by_actor_id: string or null`

    Tagged ID (`user_`/`svac_`) of the actor that created this service account.

  - `description: string or null`

    Optional free-text description.

  - `name: string`

    Admin-chosen slug identifier.

  - `organization_role: "admin" or "developer"`

    Org-level role. A token with `org:admin` scope can do only what the service account's roles allow. Rules granting `org:admin` are managed in the Console.

    - `"admin"`

    - `"developer"`

  - `updated_at: string`

    When this service account was last updated.

    format: date-time

  - `updated_by_actor_id: string or null`

    Tagged ID (`user_`/`svac_`) of the actor that last updated this service account.

#### Errors

Any method can also return the general [HTTP errors](https://platform.claude.com/docs/en/api/errors?sdk=http).

Each code below is the value of `error.details.error_code` in the response body.

- `sandbox_egress_restricted` (HTTP status 403)

  The request came from a Claude sandbox with restricted network access, which is not allowed to make this request. Send it from outside the sandbox, or from a sandbox with unrestricted network access.

#### Example

```bash
curl https://api.anthropic.com/v1/organizations/service_accounts/$SERVICE_ACCOUNT_ID \
    -H 'Content-Type: application/json' \
    -H 'anthropic-version: 2026-10-21' \
    -H "Authorization: Bearer $ANTHROPIC_API_KEY" \
    -d '{}'
```

##### Response (200)

```json
{
  "id": "svac_01SDCCSbTxrXDpWc1phhtcfK",
  "archived_at": "2019-12-27T18:11:19.117Z",
  "archived_by_actor_id": "archived_by_actor_id",
  "created_at": "2024-10-30T23:58:27.427722Z",
  "created_by_actor_id": "created_by_actor_id",
  "description": "description",
  "name": "ci-deploy-bot",
  "organization_role": "admin",
  "type": "service_account",
  "updated_at": "2024-10-30T23:58:27.427722Z",
  "updated_by_actor_id": "updated_by_actor_id"
}
```

### Archive Service Account

**POST** `/v1/organizations/service_accounts/{service_account_id}/archive`

**Requires an OAuth access token with the `org:admin` scope**, from `ant auth login --scope org:admin` or a workload identity federation rule; Admin API keys are not accepted. See [Manage WIF with the Admin API](https://platform.claude.com/docs/en/manage-claude/wif-admin-api?sdk=http).

Archive a service account.

Idempotent; re-archiving returns the service account with its original
`archived_at`. Rejected with 400 if any live (non-archived) federation
rule still targets this service account, same as issuer archival; archive
those rules first or change their target to another service account.

#### Path parameters

- `service_account_id: string`

  ID of the service account to archive.

#### Headers

- `"anthropic-version": optional string`

  The version of the Claude API you want to use.

  Read more about versioning and our version history [here](https://platform.claude.com/docs/en/api/versioning?sdk=http).

- `"anthropic-beta": optional array of AnthropicBeta`

  Optional header to specify the beta version(s) you want to use.

  - `string`

  - `"computer-use-2024-10-22"`

  - `"computer-use-2025-01-24"`

  - `"output-128k-2025-02-19"`

  - `"mcp-client-2025-04-04"`

  - `"mcp-client-2025-11-20"`

  - `"dev-full-thinking-2025-05-14"`

  - `"interleaved-thinking-2025-05-14"`

  - `"code-execution-2025-05-22"`

  - `"context-1m-2025-08-07"`

  - `"context-management-2025-06-27"`

  - `"model-context-window-exceeded-2025-08-26"`

  - `"fast-mode-2026-02-01"`

  - `"output-300k-2026-03-24"`

  - `"user-profiles-2026-03-24"`

  - `"user-profiles-2026-08-18"`

  - `"user-profiles-2026-09-04"`

  - `"advisor-tool-2026-03-01"`

  - `"managed-agents-2026-04-01"`

  - `"dreaming-2026-04-21"`

  - `"thinking-token-count-2026-05-13"`

  - `"server-side-fallback-2026-06-01"`

  - `"server-side-fallback-2026-07-01"`

  - `"fallback-credit-2026-06-01"`

  - `"fallback-credit-2026-07-01"`

  - `"agent-memory-2026-07-22"`

  - `"mid-conversation-tool-changes-2026-07-01"`

  - `"compact-2026-01-12"`

  - `"computer-use-2025-11-24"`

  - `"mcp-tunnels-2026-06-22"`

  - `"structured-outputs-2025-11-13"`

  - `"task-budgets-2026-03-13"`

  - `"thinking-display-updates-2026-08-18"`

  - `"mid-conversation-output-config-2026-07-01"`

  - `"thinking-binding-controls-2026-08-01"`

  - `"mid-conversation-system-clear-at-2026-08-21"`

  - `"compact-2026-09-04"`

  - `"inline-tools-2026-09-15"`

  - `"mcp-client-2026-09-15"`

  - `"ce-plugins-2026-09-01"`

  - `"spend-limit-reads-2026-09-26"`

  - `"telemetry-destinations-2026-08-11"`

  - `"webhooks-2026-10-07"`

  - `"admin-user-sign-out-2026-10-08"`

  - `"message-threads-2026-08-12"`

  - `"analytics-usage-cost-2026-08-24"`

  - `"experimental-claude-tag-2026-10-21"`

  - `"admin-ip-allowlist-2026-10-22"`

  - `"ce-claude-code-managed-settings-2026-10-06"`

  - `"ce-connectors-2026-09-16"`

  - `"ce-project-tags-2026-10-09"`

  - `"efs-2026-10-01"`

  - `"google-managed-data-controls-2026-09-01"`

  - `"mcp-client-2026-11-21"`

  - `"platform-efs-attestation-2026-11-05"`

  - `"resumption-2026-10-08"`

  - `"thinking-display-titles-2026-12-01"`

  - `"user-profiles-billing-2026-10-01"`

#### Returns

- `BetaServiceAccount object`

  Named non-human identity within the caller's organization.

  A service account is a pure identity: name + org. Authorization lives on
  whatever references it (federation rules).

  - `type: "service_account"`

    default: service_account

  - `id: string`

    Tagged ID of the service account.

  - `archived_at: string or null`

    If set, this service account is archived.

    format: date-time

  - `archived_by_actor_id: string or null`

    Tagged ID (`user_`/`svac_`) of the actor that archived this service account.

  - `created_at: string`

    When this service account was created.

    format: date-time

  - `created_by_actor_id: string or null`

    Tagged ID (`user_`/`svac_`) of the actor that created this service account.

  - `description: string or null`

    Optional free-text description.

  - `name: string`

    Admin-chosen slug identifier.

  - `organization_role: "admin" or "developer"`

    Org-level role. A token with `org:admin` scope can do only what the service account's roles allow. Rules granting `org:admin` are managed in the Console.

    - `"admin"`

    - `"developer"`

  - `updated_at: string`

    When this service account was last updated.

    format: date-time

  - `updated_by_actor_id: string or null`

    Tagged ID (`user_`/`svac_`) of the actor that last updated this service account.

#### Errors

Any method can also return the general [HTTP errors](https://platform.claude.com/docs/en/api/errors?sdk=http).

Each code below is the value of `error.details.error_code` in the response body.

- `api_key_requester_unconfirmed` (HTTP status 403)

  The API could not confirm that this request came from your organization, so it refused a change to an API key. If you were updating an API key, the key did not change. If you were archiving a service account, it is archived, but some of its API keys are not. If you were removing a user, they are still a member, but they may be signed out and some of their API keys may be turned off. It is safe to send the same request again. If the error continues, contact Anthropic support and give them the `request_id` from this response.

- `sandbox_egress_restricted` (HTTP status 403)

  The request came from a Claude sandbox with restricted network access, which is not allowed to make this request. Send it from outside the sandbox, or from a sandbox with unrestricted network access.

#### Example

```bash
curl https://api.anthropic.com/v1/organizations/service_accounts/$SERVICE_ACCOUNT_ID/archive \
    -X POST \
    -H 'Content-Length: 0' \
    -H 'anthropic-version: 2026-10-21' \
    -H "Authorization: Bearer $ANTHROPIC_API_KEY"
```

##### Response (200)

```json
{
  "id": "svac_01SDCCSbTxrXDpWc1phhtcfK",
  "archived_at": "2019-12-27T18:11:19.117Z",
  "archived_by_actor_id": "archived_by_actor_id",
  "created_at": "2024-10-30T23:58:27.427722Z",
  "created_by_actor_id": "created_by_actor_id",
  "description": "description",
  "name": "ci-deploy-bot",
  "organization_role": "admin",
  "type": "service_account",
  "updated_at": "2024-10-30T23:58:27.427722Z",
  "updated_by_actor_id": "updated_by_actor_id"
}
```

## Organization › Service Accounts › Workspaces

### Add Workspace To Service Account

**POST** `/v1/organizations/service_accounts/{service_account_id}/workspaces`

**Requires an OAuth access token with the `org:admin` scope**, from `ant auth login --scope org:admin` or a workload identity federation rule; Admin API keys are not accepted. See [Manage WIF with the Admin API](https://platform.claude.com/docs/en/manage-claude/wif-admin-api?sdk=http).

Add a service account to a workspace with the given `workspace_role`.

Mirror of `POST /workspaces/{workspace_id}/service_accounts`, addressed
from the service-account side; both create the same membership. If the
service account is already an explicit member of the workspace, its
`workspace_role` is replaced with the value supplied here. Archived
workspaces return 400. Archived service accounts cannot be added and are
rejected.

#### Path parameters

- `service_account_id: string`

  ID of the service account.

#### Headers

- `"anthropic-version": optional string`

  The version of the Claude API you want to use.

  Read more about versioning and our version history [here](https://platform.claude.com/docs/en/api/versioning?sdk=http).

- `"anthropic-beta": optional array of AnthropicBeta`

  Optional header to specify the beta version(s) you want to use.

  - `string`

  - `"computer-use-2024-10-22"`

  - `"computer-use-2025-01-24"`

  - `"output-128k-2025-02-19"`

  - `"mcp-client-2025-04-04"`

  - `"mcp-client-2025-11-20"`

  - `"dev-full-thinking-2025-05-14"`

  - `"interleaved-thinking-2025-05-14"`

  - `"code-execution-2025-05-22"`

  - `"context-1m-2025-08-07"`

  - `"context-management-2025-06-27"`

  - `"model-context-window-exceeded-2025-08-26"`

  - `"fast-mode-2026-02-01"`

  - `"output-300k-2026-03-24"`

  - `"user-profiles-2026-03-24"`

  - `"user-profiles-2026-08-18"`

  - `"user-profiles-2026-09-04"`

  - `"advisor-tool-2026-03-01"`

  - `"managed-agents-2026-04-01"`

  - `"dreaming-2026-04-21"`

  - `"thinking-token-count-2026-05-13"`

  - `"server-side-fallback-2026-06-01"`

  - `"server-side-fallback-2026-07-01"`

  - `"fallback-credit-2026-06-01"`

  - `"fallback-credit-2026-07-01"`

  - `"agent-memory-2026-07-22"`

  - `"mid-conversation-tool-changes-2026-07-01"`

  - `"compact-2026-01-12"`

  - `"computer-use-2025-11-24"`

  - `"mcp-tunnels-2026-06-22"`

  - `"structured-outputs-2025-11-13"`

  - `"task-budgets-2026-03-13"`

  - `"thinking-display-updates-2026-08-18"`

  - `"mid-conversation-output-config-2026-07-01"`

  - `"thinking-binding-controls-2026-08-01"`

  - `"mid-conversation-system-clear-at-2026-08-21"`

  - `"compact-2026-09-04"`

  - `"inline-tools-2026-09-15"`

  - `"mcp-client-2026-09-15"`

  - `"ce-plugins-2026-09-01"`

  - `"spend-limit-reads-2026-09-26"`

  - `"telemetry-destinations-2026-08-11"`

  - `"webhooks-2026-10-07"`

  - `"admin-user-sign-out-2026-10-08"`

  - `"message-threads-2026-08-12"`

  - `"analytics-usage-cost-2026-08-24"`

  - `"experimental-claude-tag-2026-10-21"`

  - `"admin-ip-allowlist-2026-10-22"`

  - `"ce-claude-code-managed-settings-2026-10-06"`

  - `"ce-connectors-2026-09-16"`

  - `"ce-project-tags-2026-10-09"`

  - `"efs-2026-10-01"`

  - `"google-managed-data-controls-2026-09-01"`

  - `"mcp-client-2026-11-21"`

  - `"platform-efs-attestation-2026-11-05"`

  - `"resumption-2026-10-08"`

  - `"thinking-display-titles-2026-12-01"`

  - `"user-profiles-billing-2026-10-01"`

#### Body parameters

- `workspace_id: string`

  Tagged workspace ID to add the service account to.

- `workspace_role: BetaNoBillingWorkspaceRole`

  Role to assign to the service account in this workspace.

  - `"workspace_admin"`

  - `"workspace_developer"`

  - `"workspace_restricted_developer"`

  - `"workspace_user"`

#### Returns

- `BetaServiceAccountWorkspaceMember object`

  - `type: "service_account_workspace_member"`

    default: service_account_workspace_member

  - `created_by_actor_id: string or null`

    Tagged ID (`user_...`/`svac_...`) of the actor who created this membership.

  - `implicit: boolean or null`

    True when this is the implicit default-workspace membership every service account has when no explicit membership exists. Implicit memberships have role `workspace_user` and cannot be removed.

  - `service_account_id: string`

    Tagged service account ID (`svac_...`).

  - `workspace_id: string`

    Tagged workspace ID (`wrkspc_...`).

  - `workspace_role: BetaWorkspaceRole`

    Role of the service account in this workspace. Service accounts cannot hold the `workspace_billing` role.

    - `"workspace_admin"`

    - `"workspace_billing"`

    - `"workspace_developer"`

    - `"workspace_restricted_developer"`

    - `"workspace_user"`

#### Errors

Any method can also return the general [HTTP errors](https://platform.claude.com/docs/en/api/errors?sdk=http).

Each code below is the value of `error.details.error_code` in the response body.

- `sandbox_egress_restricted` (HTTP status 403)

  The request came from a Claude sandbox with restricted network access, which is not allowed to make this request. Send it from outside the sandbox, or from a sandbox with unrestricted network access.

#### Example

```bash
curl https://api.anthropic.com/v1/organizations/service_accounts/$SERVICE_ACCOUNT_ID/workspaces \
    -H 'Content-Type: application/json' \
    -H 'anthropic-version: 2026-10-21' \
    -H "Authorization: Bearer $ANTHROPIC_API_KEY" \
    -d '{
          "workspace_id": "workspace_id",
          "workspace_role": "workspace_admin"
        }'
```

##### Response (200)

```json
{
  "created_by_actor_id": "created_by_actor_id",
  "implicit": true,
  "service_account_id": "service_account_id",
  "type": "service_account_workspace_member",
  "workspace_id": "workspace_id",
  "workspace_role": "workspace_admin"
}
```

### List Workspaces For Service Account

**GET** `/v1/organizations/service_accounts/{service_account_id}/workspaces`

**Requires an OAuth access token with the `org:admin` scope**, from `ant auth login --scope org:admin` or a workload identity federation rule; Admin API keys are not accepted. See [Manage WIF with the Admin API](https://platform.claude.com/docs/en/manage-claude/wif-admin-api?sdk=http).

List the workspaces a service account is a member of.

Each entry includes the service account's `workspace_role` in that
workspace. Use `limit` and the `next_page` cursor to paginate. When the
service account has no explicit default-workspace membership, the
implicit (`implicit: true`) membership is returned as the first entry on
the first page; with `limit=1` the first page may return up to 2 entries
(the implicit entry plus one explicit membership) so a pagination cursor
can be derived. Memberships are returned only while
the service account is active. Without a `page` cursor, an archived
service account returns an empty list. A `page` cursor that does not
match an active membership returns a 400 invalid-request error. A cursor
stops matching when the membership is removed, the workspace is deleted,
or the service account is archived. Restart pagination from the first
page to recover.

#### Path parameters

- `service_account_id: string`

  ID of the service account.

#### Query parameters

- `limit: optional number`

  Number of results per page.

  default: 20, minimum: 1, maximum: 100

- `page: optional string`

  Opaque cursor from a previous response's `next_page`.

#### Headers

- `"anthropic-version": optional string`

  The version of the Claude API you want to use.

  Read more about versioning and our version history [here](https://platform.claude.com/docs/en/api/versioning?sdk=http).

- `"anthropic-beta": optional array of AnthropicBeta`

  Optional header to specify the beta version(s) you want to use.

  - `string`

  - `"computer-use-2024-10-22"`

  - `"computer-use-2025-01-24"`

  - `"output-128k-2025-02-19"`

  - `"mcp-client-2025-04-04"`

  - `"mcp-client-2025-11-20"`

  - `"dev-full-thinking-2025-05-14"`

  - `"interleaved-thinking-2025-05-14"`

  - `"code-execution-2025-05-22"`

  - `"context-1m-2025-08-07"`

  - `"context-management-2025-06-27"`

  - `"model-context-window-exceeded-2025-08-26"`

  - `"fast-mode-2026-02-01"`

  - `"output-300k-2026-03-24"`

  - `"user-profiles-2026-03-24"`

  - `"user-profiles-2026-08-18"`

  - `"user-profiles-2026-09-04"`

  - `"advisor-tool-2026-03-01"`

  - `"managed-agents-2026-04-01"`

  - `"dreaming-2026-04-21"`

  - `"thinking-token-count-2026-05-13"`

  - `"server-side-fallback-2026-06-01"`

  - `"server-side-fallback-2026-07-01"`

  - `"fallback-credit-2026-06-01"`

  - `"fallback-credit-2026-07-01"`

  - `"agent-memory-2026-07-22"`

  - `"mid-conversation-tool-changes-2026-07-01"`

  - `"compact-2026-01-12"`

  - `"computer-use-2025-11-24"`

  - `"mcp-tunnels-2026-06-22"`

  - `"structured-outputs-2025-11-13"`

  - `"task-budgets-2026-03-13"`

  - `"thinking-display-updates-2026-08-18"`

  - `"mid-conversation-output-config-2026-07-01"`

  - `"thinking-binding-controls-2026-08-01"`

  - `"mid-conversation-system-clear-at-2026-08-21"`

  - `"compact-2026-09-04"`

  - `"inline-tools-2026-09-15"`

  - `"mcp-client-2026-09-15"`

  - `"ce-plugins-2026-09-01"`

  - `"spend-limit-reads-2026-09-26"`

  - `"telemetry-destinations-2026-08-11"`

  - `"webhooks-2026-10-07"`

  - `"admin-user-sign-out-2026-10-08"`

  - `"message-threads-2026-08-12"`

  - `"analytics-usage-cost-2026-08-24"`

  - `"experimental-claude-tag-2026-10-21"`

  - `"admin-ip-allowlist-2026-10-22"`

  - `"ce-claude-code-managed-settings-2026-10-06"`

  - `"ce-connectors-2026-09-16"`

  - `"ce-project-tags-2026-10-09"`

  - `"efs-2026-10-01"`

  - `"google-managed-data-controls-2026-09-01"`

  - `"mcp-client-2026-11-21"`

  - `"platform-efs-attestation-2026-11-05"`

  - `"resumption-2026-10-08"`

  - `"thinking-display-titles-2026-12-01"`

  - `"user-profiles-billing-2026-10-01"`

#### Returns

- `data: array of BetaServiceAccountWorkspaceMember`

  - `type: "service_account_workspace_member"`

    default: service_account_workspace_member

  - `created_by_actor_id: string or null`

    Tagged ID (`user_...`/`svac_...`) of the actor who created this membership.

  - `implicit: boolean or null`

    True when this is the implicit default-workspace membership every service account has when no explicit membership exists. Implicit memberships have role `workspace_user` and cannot be removed.

  - `service_account_id: string`

    Tagged service account ID (`svac_...`).

  - `workspace_id: string`

    Tagged workspace ID (`wrkspc_...`).

  - `workspace_role: BetaWorkspaceRole`

    Role of the service account in this workspace. Service accounts cannot hold the `workspace_billing` role.

    - `"workspace_admin"`

    - `"workspace_billing"`

    - `"workspace_developer"`

    - `"workspace_restricted_developer"`

    - `"workspace_user"`

- `next_page: string or null`

  Opaque cursor for the next page, or null if no more results.

#### Example

```bash
curl https://api.anthropic.com/v1/organizations/service_accounts/$SERVICE_ACCOUNT_ID/workspaces \
    -H 'anthropic-version: 2026-10-21' \
    -H "Authorization: Bearer $ANTHROPIC_API_KEY"
```

##### Response (200)

```json
{
  "data": [
    {
      "created_by_actor_id": "created_by_actor_id",
      "implicit": true,
      "service_account_id": "service_account_id",
      "type": "service_account_workspace_member",
      "workspace_id": "workspace_id",
      "workspace_role": "workspace_admin"
    }
  ],
  "next_page": "next_page"
}
```

### Remove Workspace From Service Account

**DELETE** `/v1/organizations/service_accounts/{service_account_id}/workspaces/{workspace_id}`

**Requires an OAuth access token with the `org:admin` scope**, from `ant auth login --scope org:admin` or a workload identity federation rule; Admin API keys are not accepted. See [Manage WIF with the Admin API](https://platform.claude.com/docs/en/manage-claude/wif-admin-api?sdk=http).

Remove a service account from a workspace.

Mirror of `DELETE /workspaces/{workspace_id}/service_accounts/{service_account_id}`,
addressed from the service-account side. Removal is idempotent (returns
200 even if the membership was already removed). A DELETE against the
implicit default-workspace membership returns 200 but is a no-op and the
membership persists; deleting an explicit default-workspace row reverts
to the implicit `workspace_user` membership. Archived workspaces return
400.

#### Path parameters

- `service_account_id: string`

  ID of the service account.

- `workspace_id: string`

  ID of the workspace.

#### Headers

- `"anthropic-version": optional string`

  The version of the Claude API you want to use.

  Read more about versioning and our version history [here](https://platform.claude.com/docs/en/api/versioning?sdk=http).

- `"anthropic-beta": optional array of AnthropicBeta`

  Optional header to specify the beta version(s) you want to use.

  - `string`

  - `"computer-use-2024-10-22"`

  - `"computer-use-2025-01-24"`

  - `"output-128k-2025-02-19"`

  - `"mcp-client-2025-04-04"`

  - `"mcp-client-2025-11-20"`

  - `"dev-full-thinking-2025-05-14"`

  - `"interleaved-thinking-2025-05-14"`

  - `"code-execution-2025-05-22"`

  - `"context-1m-2025-08-07"`

  - `"context-management-2025-06-27"`

  - `"model-context-window-exceeded-2025-08-26"`

  - `"fast-mode-2026-02-01"`

  - `"output-300k-2026-03-24"`

  - `"user-profiles-2026-03-24"`

  - `"user-profiles-2026-08-18"`

  - `"user-profiles-2026-09-04"`

  - `"advisor-tool-2026-03-01"`

  - `"managed-agents-2026-04-01"`

  - `"dreaming-2026-04-21"`

  - `"thinking-token-count-2026-05-13"`

  - `"server-side-fallback-2026-06-01"`

  - `"server-side-fallback-2026-07-01"`

  - `"fallback-credit-2026-06-01"`

  - `"fallback-credit-2026-07-01"`

  - `"agent-memory-2026-07-22"`

  - `"mid-conversation-tool-changes-2026-07-01"`

  - `"compact-2026-01-12"`

  - `"computer-use-2025-11-24"`

  - `"mcp-tunnels-2026-06-22"`

  - `"structured-outputs-2025-11-13"`

  - `"task-budgets-2026-03-13"`

  - `"thinking-display-updates-2026-08-18"`

  - `"mid-conversation-output-config-2026-07-01"`

  - `"thinking-binding-controls-2026-08-01"`

  - `"mid-conversation-system-clear-at-2026-08-21"`

  - `"compact-2026-09-04"`

  - `"inline-tools-2026-09-15"`

  - `"mcp-client-2026-09-15"`

  - `"ce-plugins-2026-09-01"`

  - `"spend-limit-reads-2026-09-26"`

  - `"telemetry-destinations-2026-08-11"`

  - `"webhooks-2026-10-07"`

  - `"admin-user-sign-out-2026-10-08"`

  - `"message-threads-2026-08-12"`

  - `"analytics-usage-cost-2026-08-24"`

  - `"experimental-claude-tag-2026-10-21"`

  - `"admin-ip-allowlist-2026-10-22"`

  - `"ce-claude-code-managed-settings-2026-10-06"`

  - `"ce-connectors-2026-09-16"`

  - `"ce-project-tags-2026-10-09"`

  - `"efs-2026-10-01"`

  - `"google-managed-data-controls-2026-09-01"`

  - `"mcp-client-2026-11-21"`

  - `"platform-efs-attestation-2026-11-05"`

  - `"resumption-2026-10-08"`

  - `"thinking-display-titles-2026-12-01"`

  - `"user-profiles-billing-2026-10-01"`

#### Returns

- `type: "service_account_workspace_member_deleted"`

  default: service_account_workspace_member_deleted

- `service_account_id: string`

  Tagged service account ID (`svac_...`) named in the delete request. Removal is idempotent; see the endpoint description for the implicit-membership no-op.

- `workspace_id: string`

  Tagged workspace ID (`wrkspc_...`) named in the delete request.

#### Errors

Any method can also return the general [HTTP errors](https://platform.claude.com/docs/en/api/errors?sdk=http).

Each code below is the value of `error.details.error_code` in the response body.

- `sandbox_egress_restricted` (HTTP status 403)

  The request came from a Claude sandbox with restricted network access, which is not allowed to make this request. Send it from outside the sandbox, or from a sandbox with unrestricted network access.

#### Example

```bash
curl https://api.anthropic.com/v1/organizations/service_accounts/$SERVICE_ACCOUNT_ID/workspaces/$WORKSPACE_ID \
    -X DELETE \
    -H 'anthropic-version: 2026-10-21' \
    -H "Authorization: Bearer $ANTHROPIC_API_KEY"
```

##### Response (200)

```json
{
  "service_account_id": "service_account_id",
  "type": "service_account_workspace_member_deleted",
  "workspace_id": "workspace_id"
}
```

## Organization › External Storage

### Create External Storage

**POST** `/v1/organizations/external_storage`

Register a bucket in the organization's own cloud account. It is saved
as `pending_configuration` and verified when activated.

#### Headers

- `"anthropic-version": optional string`

  The version of the Claude API you want to use.

  Read more about versioning and our version history [here](https://platform.claude.com/docs/en/api/versioning?sdk=http).

- `"anthropic-beta": array of AnthropicBeta`

  This endpoint is in beta: requests must send `efs-2026-10-01` in this header.

  - `string`

  - `"computer-use-2024-10-22"`

  - `"computer-use-2025-01-24"`

  - `"output-128k-2025-02-19"`

  - `"mcp-client-2025-04-04"`

  - `"mcp-client-2025-11-20"`

  - `"dev-full-thinking-2025-05-14"`

  - `"interleaved-thinking-2025-05-14"`

  - `"code-execution-2025-05-22"`

  - `"context-1m-2025-08-07"`

  - `"context-management-2025-06-27"`

  - `"model-context-window-exceeded-2025-08-26"`

  - `"fast-mode-2026-02-01"`

  - `"output-300k-2026-03-24"`

  - `"user-profiles-2026-03-24"`

  - `"user-profiles-2026-08-18"`

  - `"user-profiles-2026-09-04"`

  - `"advisor-tool-2026-03-01"`

  - `"managed-agents-2026-04-01"`

  - `"dreaming-2026-04-21"`

  - `"thinking-token-count-2026-05-13"`

  - `"server-side-fallback-2026-06-01"`

  - `"server-side-fallback-2026-07-01"`

  - `"fallback-credit-2026-06-01"`

  - `"fallback-credit-2026-07-01"`

  - `"agent-memory-2026-07-22"`

  - `"mid-conversation-tool-changes-2026-07-01"`

  - `"compact-2026-01-12"`

  - `"computer-use-2025-11-24"`

  - `"mcp-tunnels-2026-06-22"`

  - `"structured-outputs-2025-11-13"`

  - `"task-budgets-2026-03-13"`

  - `"thinking-display-updates-2026-08-18"`

  - `"mid-conversation-output-config-2026-07-01"`

  - `"thinking-binding-controls-2026-08-01"`

  - `"mid-conversation-system-clear-at-2026-08-21"`

  - `"compact-2026-09-04"`

  - `"inline-tools-2026-09-15"`

  - `"mcp-client-2026-09-15"`

  - `"ce-plugins-2026-09-01"`

  - `"spend-limit-reads-2026-09-26"`

  - `"telemetry-destinations-2026-08-11"`

  - `"webhooks-2026-10-07"`

  - `"admin-user-sign-out-2026-10-08"`

  - `"message-threads-2026-08-12"`

  - `"analytics-usage-cost-2026-08-24"`

  - `"experimental-claude-tag-2026-10-21"`

  - `"admin-ip-allowlist-2026-10-22"`

  - `"ce-claude-code-managed-settings-2026-10-06"`

  - `"ce-connectors-2026-09-16"`

  - `"ce-project-tags-2026-10-09"`

  - `"efs-2026-10-01"`

  - `"google-managed-data-controls-2026-09-01"`

  - `"mcp-client-2026-11-21"`

  - `"platform-efs-attestation-2026-11-05"`

  - `"resumption-2026-10-08"`

  - `"thinking-display-titles-2026-12-01"`

  - `"user-profiles-billing-2026-10-01"`

#### Body parameters

- `provider_config: BetaAWSExternalStorageConfigParam or BetaGCPExternalStorageConfigParam`

  - `BetaAWSExternalStorageConfigParam object`

    An Amazon S3 bucket.

    - `type: "aws"`

    - `account_id: string`

      12-digit ID of the AWS account that owns the bucket.

    - `bucket_name: string`

      The bucket's name, without `s3://`: 3 to 63 lower-case letters, digits and hyphens, starting and ending with a letter or digit.

    - `region: string`

      The bucket's AWS region. Activating the storage fails if Anthropic can't use buckets in that region.

  - `BetaGCPExternalStorageConfigParam object`

    A Google Cloud Storage bucket.

    - `type: "gcp"`

    - `bucket_name: string`

      The bucket's name, without `gs://`: 3 to 63 lower-case letters, digits and hyphens, starting and ending with a letter or digit. It can't start with `goog` or contain `google`.

    - `project_number: string`

      Project number, not project ID, of the Google Cloud project that holds the bucket.

    - `region: string`

      The bucket's Google Cloud region, such as `us-east5`: one of the single regions that the setup guide lists. Dual-regions and multi-regions aren't supported.

- `display_name: optional string or null`

  Human-friendly display name.

  minLength: 1, maxLength: 255

- `user_profile_id: optional string or null`

  The user profile to bind the storage to. It can't be changed later. The storage can be attached only to Workspaces with this profile, and the bucket's setup must name the same ID.

#### Returns

- `BetaExternalStorage object`

  A storage bucket in the organization's own cloud account. Anthropic writes
  inference data to it from each Workspace it is attached to.

  - `type: "external_storage"`

    default: external_storage

  - `id: string`

    The External Storage ID, which starts with `estrg_`. Through Claude Platform on AWS, storage whose `provider_config.type` is `aws` has its bucket ARN as its ID instead: `arn:<partition>:s3:::<bucket_name>`, where `<partition>` is the partition of the bucket's region.

  - `created_at: string`

    format: date-time

  - `display_name: string or null`

    Human-friendly display name. Null if none was set.

  - `provider_config: BetaAWSExternalStorageConfig or BetaGCPExternalStorageConfig`

    - `BetaAWSExternalStorageConfig object`

      An Amazon S3 bucket.

      - `type: "aws"`

        default: aws

      - `account_id: string`

        12-digit ID of the AWS account that owns the bucket.

      - `bucket_name: string`

        The bucket's name, without `s3://`.

      - `region: string`

        The bucket's AWS region.

    - `BetaGCPExternalStorageConfig object`

      A Google Cloud Storage bucket.

      - `type: "gcp"`

        default: gcp

      - `bucket_name: string`

        The bucket's name, without `gs://`.

      - `project_number: string`

        Number of the Google Cloud project that holds the bucket.

      - `region: string`

        The bucket's Google Cloud region.

  - `setup_template_version: string or null`

    The version of Anthropic's setup template whose IAM role names this storage was found to use at activation. Null if no version was recorded, as for storage not yet activated or not on S3.

  - `status: BetaPendingConfigurationExternalStorageStatus or BetaAvailableExternalStorageStatus or BetaActiveExternalStorageStatus or BetaDrainingExternalStorageStatus`

    - `BetaPendingConfigurationExternalStorageStatus object`

      The storage isn't verified yet.

      - `type: "pending_configuration"`

        default: pending_configuration

    - `BetaAvailableExternalStorageStatus object`

      The storage is verified, no Workspace has it attached, and Anthropic doesn't use
      the bucket.

      - `type: "available"`

        default: available

      - `healthy: boolean`

        Whether the bucket passed its latest recorded check. It can stay `true` after the bucket stops working, so don't use it for monitoring.

      - `last_checked_at: string`

        When the bucket's latest recorded check ran, in RFC 3339.

        format: date-time

    - `BetaActiveExternalStorageStatus object`

      At least one Workspace has the storage attached.

      - `type: "active"`

        default: active

      - `healthy: boolean`

        Whether the bucket passed its latest recorded check. It can stay `true` after the bucket stops working, so don't use it for monitoring.

      - `last_checked_at: string`

        When the bucket's latest recorded check ran, in RFC 3339.

        format: date-time

    - `BetaDrainingExternalStorageStatus object`

      No Workspace has the storage attached. A Workspace can attach it again, unless
      `removal_started` is true.

      - `type: "draining"`

        default: draining

      - `healthy: boolean`

        Whether the bucket passed its latest recorded check. It can stay `true` after the bucket stops working, so don't use it for monitoring.

      - `last_checked_at: string`

        When the bucket's latest recorded check ran, in RFC 3339.

        format: date-time

      - `removal_started: boolean`

        True once a delete has started removing this storage, which can't be undone. It then can't be attached, and another delete finishes the removal.

        default: false

  - `updated_at: string`

    format: date-time

  - `user_profile_id: string or null`

    The user profile the storage is bound to, or null.

#### Errors

Any method can also return the general [HTTP errors](https://platform.claude.com/docs/en/api/errors?sdk=http).

Each code below is the value of `error.details.error_code` in the response body.

- `access_transparency_required` (HTTP status 400)

  The request needs Access Transparency, which is off, and can't turn it on. The error's `message` says what to do next.

- `grant_required` (HTTP status 400)

  Anthropic has not approved External Storage for the organization, for the Workspace or, for storage bound to a user profile, for that user profile. Contact your Anthropic account team.

- `organization_not_eligible` (HTTP status 400)

  The feature isn't offered to this organization. The error's `message` names the kind of organization or, when it names none, says to contact your Anthropic account team.

- `provider_not_allowed` (HTTP status 400)

  The request can't use External Storage on this cloud provider. The error's message says why.

- `unsupported_region` (HTTP status 400)

  `provider_config.region` is not a region where External Storage is available.

- `user_profile_not_found` (HTTP status 400)

  The request depends on a user profile that does not exist in the organization or is no longer active. The request either names this user profile by ID, or names a resource, such as an External Key, that is bound to it.

- `sandbox_egress_restricted` (HTTP status 403)

  The request came from a Claude sandbox with restricted network access, which is not allowed to make this request. Send it from outside the sandbox, or from a sandbox with unrestricted network access.

- `storage_already_registered` (HTTP status 409)

  The organization already has External Storage for this bucket that it has not deleted. List the organization's External Storage to find it.

- `authorization_check_unavailable` (HTTP status 503)

  One of the organization's approvals from Anthropic could not be read right now, so nothing was done. Retry, after the `Retry-After` delay if the response gives one.

#### Example

```bash
curl https://api.anthropic.com/v1/organizations/external_storage \
    -H 'Content-Type: application/json' \
    -H 'anthropic-version: 2026-10-21' \
    -H 'anthropic-beta: efs-2026-10-01' \
    -H "Authorization: Bearer $ANTHROPIC_API_KEY" \
    -d '{
          "provider_config": {
            "account_id": "111122223333",
            "bucket_name": "acme-safety-retention",
            "region": "us-east-1",
            "type": "aws"
          },
          "user_profile_id": "uprof_01SDCCSbTxrXDpWc1phhtcfK"
        }'
```

##### Response (200)

```json
{
  "id": "estrg_01SDCCSbTxrXDpWc1phhtcfK",
  "created_at": "2024-10-30T23:58:27.427722Z",
  "display_name": "display_name",
  "provider_config": {
    "account_id": "111122223333",
    "bucket_name": "acme-safety-retention",
    "region": "us-east-1",
    "type": "aws"
  },
  "setup_template_version": "2",
  "status": {
    "type": "pending_configuration"
  },
  "type": "external_storage",
  "updated_at": "2024-10-30T23:58:27.427722Z",
  "user_profile_id": "uprof_01SDCCSbTxrXDpWc1phhtcfK"
}
```

#### Example (Claude Platform on AWS)

```bash
curl https://aws-external-anthropic.$AWS_REGION.api.aws/v1/organizations/external_storage \
    -H 'Content-Type: application/json' \
    -H 'anthropic-version: 2026-10-21' \
    -H 'anthropic-beta: efs-2026-10-01' \
    --aws-sigv4 "aws:amz:$AWS_REGION:aws-external-anthropic" \
    --user "$AWS_ACCESS_KEY_ID:$AWS_SECRET_ACCESS_KEY" \
    -H "x-amz-security-token: $AWS_SESSION_TOKEN" \
    -H "anthropic-workspace-id: $ANTHROPIC_AWS_WORKSPACE_ID" \
    -d '{
          "provider_config": {
            "account_id": "111122223333",
            "bucket_name": "acme-safety-retention",
            "region": "us-east-1",
            "type": "aws"
          },
          "user_profile_id": "uprof_01SDCCSbTxrXDpWc1phhtcfK"
        }'
```

### List External Storage

**GET** `/v1/organizations/external_storage`

List the organization's External Storage, newest first.

#### Query parameters

- `limit: optional number`

  Number of results per page.

  default: 20, minimum: 1, maximum: 1000

- `page: optional string`

  Opaque cursor from a previous response's `next_page`.

- `"user_profile_ids[]": optional array of string`

  Returns only External Storage bound to one of these user profile IDs (`uprof_...`). An empty entry matches storage bound to no user profile. At most 10 entries, counting repeats.

  maxItems: 10

#### Headers

- `"anthropic-version": optional string`

  The version of the Claude API you want to use.

  Read more about versioning and our version history [here](https://platform.claude.com/docs/en/api/versioning?sdk=http).

- `"anthropic-beta": array of AnthropicBeta`

  This endpoint is in beta: requests must send `efs-2026-10-01` in this header.

  - `string`

  - `"computer-use-2024-10-22"`

  - `"computer-use-2025-01-24"`

  - `"output-128k-2025-02-19"`

  - `"mcp-client-2025-04-04"`

  - `"mcp-client-2025-11-20"`

  - `"dev-full-thinking-2025-05-14"`

  - `"interleaved-thinking-2025-05-14"`

  - `"code-execution-2025-05-22"`

  - `"context-1m-2025-08-07"`

  - `"context-management-2025-06-27"`

  - `"model-context-window-exceeded-2025-08-26"`

  - `"fast-mode-2026-02-01"`

  - `"output-300k-2026-03-24"`

  - `"user-profiles-2026-03-24"`

  - `"user-profiles-2026-08-18"`

  - `"user-profiles-2026-09-04"`

  - `"advisor-tool-2026-03-01"`

  - `"managed-agents-2026-04-01"`

  - `"dreaming-2026-04-21"`

  - `"thinking-token-count-2026-05-13"`

  - `"server-side-fallback-2026-06-01"`

  - `"server-side-fallback-2026-07-01"`

  - `"fallback-credit-2026-06-01"`

  - `"fallback-credit-2026-07-01"`

  - `"agent-memory-2026-07-22"`

  - `"mid-conversation-tool-changes-2026-07-01"`

  - `"compact-2026-01-12"`

  - `"computer-use-2025-11-24"`

  - `"mcp-tunnels-2026-06-22"`

  - `"structured-outputs-2025-11-13"`

  - `"task-budgets-2026-03-13"`

  - `"thinking-display-updates-2026-08-18"`

  - `"mid-conversation-output-config-2026-07-01"`

  - `"thinking-binding-controls-2026-08-01"`

  - `"mid-conversation-system-clear-at-2026-08-21"`

  - `"compact-2026-09-04"`

  - `"inline-tools-2026-09-15"`

  - `"mcp-client-2026-09-15"`

  - `"ce-plugins-2026-09-01"`

  - `"spend-limit-reads-2026-09-26"`

  - `"telemetry-destinations-2026-08-11"`

  - `"webhooks-2026-10-07"`

  - `"admin-user-sign-out-2026-10-08"`

  - `"message-threads-2026-08-12"`

  - `"analytics-usage-cost-2026-08-24"`

  - `"experimental-claude-tag-2026-10-21"`

  - `"admin-ip-allowlist-2026-10-22"`

  - `"ce-claude-code-managed-settings-2026-10-06"`

  - `"ce-connectors-2026-09-16"`

  - `"ce-project-tags-2026-10-09"`

  - `"efs-2026-10-01"`

  - `"google-managed-data-controls-2026-09-01"`

  - `"mcp-client-2026-11-21"`

  - `"platform-efs-attestation-2026-11-05"`

  - `"resumption-2026-10-08"`

  - `"thinking-display-titles-2026-12-01"`

  - `"user-profiles-billing-2026-10-01"`

#### Returns

- `data: array of BetaExternalStorage`

  - `type: "external_storage"`

    default: external_storage

  - `id: string`

    The External Storage ID, which starts with `estrg_`. Through Claude Platform on AWS, storage whose `provider_config.type` is `aws` has its bucket ARN as its ID instead: `arn:<partition>:s3:::<bucket_name>`, where `<partition>` is the partition of the bucket's region.

  - `created_at: string`

    format: date-time

  - `display_name: string or null`

    Human-friendly display name. Null if none was set.

  - `provider_config: BetaAWSExternalStorageConfig or BetaGCPExternalStorageConfig`

    - `BetaAWSExternalStorageConfig object`

      An Amazon S3 bucket.

      - `type: "aws"`

        default: aws

      - `account_id: string`

        12-digit ID of the AWS account that owns the bucket.

      - `bucket_name: string`

        The bucket's name, without `s3://`.

      - `region: string`

        The bucket's AWS region.

    - `BetaGCPExternalStorageConfig object`

      A Google Cloud Storage bucket.

      - `type: "gcp"`

        default: gcp

      - `bucket_name: string`

        The bucket's name, without `gs://`.

      - `project_number: string`

        Number of the Google Cloud project that holds the bucket.

      - `region: string`

        The bucket's Google Cloud region.

  - `setup_template_version: string or null`

    The version of Anthropic's setup template whose IAM role names this storage was found to use at activation. Null if no version was recorded, as for storage not yet activated or not on S3.

  - `status: BetaPendingConfigurationExternalStorageStatus or BetaAvailableExternalStorageStatus or BetaActiveExternalStorageStatus or BetaDrainingExternalStorageStatus`

    - `BetaPendingConfigurationExternalStorageStatus object`

      The storage isn't verified yet.

      - `type: "pending_configuration"`

        default: pending_configuration

    - `BetaAvailableExternalStorageStatus object`

      The storage is verified, no Workspace has it attached, and Anthropic doesn't use
      the bucket.

      - `type: "available"`

        default: available

      - `healthy: boolean`

        Whether the bucket passed its latest recorded check. It can stay `true` after the bucket stops working, so don't use it for monitoring.

      - `last_checked_at: string`

        When the bucket's latest recorded check ran, in RFC 3339.

        format: date-time

    - `BetaActiveExternalStorageStatus object`

      At least one Workspace has the storage attached.

      - `type: "active"`

        default: active

      - `healthy: boolean`

        Whether the bucket passed its latest recorded check. It can stay `true` after the bucket stops working, so don't use it for monitoring.

      - `last_checked_at: string`

        When the bucket's latest recorded check ran, in RFC 3339.

        format: date-time

    - `BetaDrainingExternalStorageStatus object`

      No Workspace has the storage attached. A Workspace can attach it again, unless
      `removal_started` is true.

      - `type: "draining"`

        default: draining

      - `healthy: boolean`

        Whether the bucket passed its latest recorded check. It can stay `true` after the bucket stops working, so don't use it for monitoring.

      - `last_checked_at: string`

        When the bucket's latest recorded check ran, in RFC 3339.

        format: date-time

      - `removal_started: boolean`

        True once a delete has started removing this storage, which can't be undone. It then can't be attached, and another delete finishes the removal.

        default: false

  - `updated_at: string`

    format: date-time

  - `user_profile_id: string or null`

    The user profile the storage is bound to, or null.

- `next_page: string or null`

  Opaque cursor for the next page, or null if no more results. Pass as `?page=` to fetch the next page.

#### Example

```bash
curl https://api.anthropic.com/v1/organizations/external_storage \
    -H 'anthropic-version: 2026-10-21' \
    -H 'anthropic-beta: efs-2026-10-01' \
    -H "Authorization: Bearer $ANTHROPIC_API_KEY"
```

##### Response (200)

```json
{
  "data": [
    {
      "id": "estrg_01SDCCSbTxrXDpWc1phhtcfK",
      "created_at": "2024-10-30T23:58:27.427722Z",
      "display_name": "display_name",
      "provider_config": {
        "account_id": "111122223333",
        "bucket_name": "acme-safety-retention",
        "region": "us-east-1",
        "type": "aws"
      },
      "setup_template_version": "2",
      "status": {
        "type": "pending_configuration"
      },
      "type": "external_storage",
      "updated_at": "2024-10-30T23:58:27.427722Z",
      "user_profile_id": "uprof_01SDCCSbTxrXDpWc1phhtcfK"
    }
  ],
  "next_page": "next_page"
}
```

#### Example (Claude Platform on AWS)

```bash
curl https://aws-external-anthropic.$AWS_REGION.api.aws/v1/organizations/external_storage \
    -H 'anthropic-version: 2026-10-21' \
    -H 'anthropic-beta: efs-2026-10-01' \
    --aws-sigv4 "aws:amz:$AWS_REGION:aws-external-anthropic" \
    --user "$AWS_ACCESS_KEY_ID:$AWS_SECRET_ACCESS_KEY" \
    -H "x-amz-security-token: $AWS_SESSION_TOKEN" \
    -H "anthropic-workspace-id: $ANTHROPIC_AWS_WORKSPACE_ID"
```

### Get External Storage

**GET** `/v1/organizations/external_storage/{external_storage_id}`

Get one External Storage in the organization.

#### Path parameters

- `external_storage_id: string`

  The External Storage ID, which starts with `estrg_`. Through Claude Platform on AWS, storage whose `provider_config.type` is `aws` has its bucket ARN as its ID instead: `arn:<partition>:s3:::<bucket_name>`, where `<partition>` is the partition of the bucket's region.

#### Headers

- `"anthropic-version": optional string`

  The version of the Claude API you want to use.

  Read more about versioning and our version history [here](https://platform.claude.com/docs/en/api/versioning?sdk=http).

- `"anthropic-beta": array of AnthropicBeta`

  This endpoint is in beta: requests must send `efs-2026-10-01` in this header.

  - `string`

  - `"computer-use-2024-10-22"`

  - `"computer-use-2025-01-24"`

  - `"output-128k-2025-02-19"`

  - `"mcp-client-2025-04-04"`

  - `"mcp-client-2025-11-20"`

  - `"dev-full-thinking-2025-05-14"`

  - `"interleaved-thinking-2025-05-14"`

  - `"code-execution-2025-05-22"`

  - `"context-1m-2025-08-07"`

  - `"context-management-2025-06-27"`

  - `"model-context-window-exceeded-2025-08-26"`

  - `"fast-mode-2026-02-01"`

  - `"output-300k-2026-03-24"`

  - `"user-profiles-2026-03-24"`

  - `"user-profiles-2026-08-18"`

  - `"user-profiles-2026-09-04"`

  - `"advisor-tool-2026-03-01"`

  - `"managed-agents-2026-04-01"`

  - `"dreaming-2026-04-21"`

  - `"thinking-token-count-2026-05-13"`

  - `"server-side-fallback-2026-06-01"`

  - `"server-side-fallback-2026-07-01"`

  - `"fallback-credit-2026-06-01"`

  - `"fallback-credit-2026-07-01"`

  - `"agent-memory-2026-07-22"`

  - `"mid-conversation-tool-changes-2026-07-01"`

  - `"compact-2026-01-12"`

  - `"computer-use-2025-11-24"`

  - `"mcp-tunnels-2026-06-22"`

  - `"structured-outputs-2025-11-13"`

  - `"task-budgets-2026-03-13"`

  - `"thinking-display-updates-2026-08-18"`

  - `"mid-conversation-output-config-2026-07-01"`

  - `"thinking-binding-controls-2026-08-01"`

  - `"mid-conversation-system-clear-at-2026-08-21"`

  - `"compact-2026-09-04"`

  - `"inline-tools-2026-09-15"`

  - `"mcp-client-2026-09-15"`

  - `"ce-plugins-2026-09-01"`

  - `"spend-limit-reads-2026-09-26"`

  - `"telemetry-destinations-2026-08-11"`

  - `"webhooks-2026-10-07"`

  - `"admin-user-sign-out-2026-10-08"`

  - `"message-threads-2026-08-12"`

  - `"analytics-usage-cost-2026-08-24"`

  - `"experimental-claude-tag-2026-10-21"`

  - `"admin-ip-allowlist-2026-10-22"`

  - `"ce-claude-code-managed-settings-2026-10-06"`

  - `"ce-connectors-2026-09-16"`

  - `"ce-project-tags-2026-10-09"`

  - `"efs-2026-10-01"`

  - `"google-managed-data-controls-2026-09-01"`

  - `"mcp-client-2026-11-21"`

  - `"platform-efs-attestation-2026-11-05"`

  - `"resumption-2026-10-08"`

  - `"thinking-display-titles-2026-12-01"`

  - `"user-profiles-billing-2026-10-01"`

#### Returns

- `BetaExternalStorage object`

  A storage bucket in the organization's own cloud account. Anthropic writes
  inference data to it from each Workspace it is attached to.

  - `type: "external_storage"`

    default: external_storage

  - `id: string`

    The External Storage ID, which starts with `estrg_`. Through Claude Platform on AWS, storage whose `provider_config.type` is `aws` has its bucket ARN as its ID instead: `arn:<partition>:s3:::<bucket_name>`, where `<partition>` is the partition of the bucket's region.

  - `created_at: string`

    format: date-time

  - `display_name: string or null`

    Human-friendly display name. Null if none was set.

  - `provider_config: BetaAWSExternalStorageConfig or BetaGCPExternalStorageConfig`

    - `BetaAWSExternalStorageConfig object`

      An Amazon S3 bucket.

      - `type: "aws"`

        default: aws

      - `account_id: string`

        12-digit ID of the AWS account that owns the bucket.

      - `bucket_name: string`

        The bucket's name, without `s3://`.

      - `region: string`

        The bucket's AWS region.

    - `BetaGCPExternalStorageConfig object`

      A Google Cloud Storage bucket.

      - `type: "gcp"`

        default: gcp

      - `bucket_name: string`

        The bucket's name, without `gs://`.

      - `project_number: string`

        Number of the Google Cloud project that holds the bucket.

      - `region: string`

        The bucket's Google Cloud region.

  - `setup_template_version: string or null`

    The version of Anthropic's setup template whose IAM role names this storage was found to use at activation. Null if no version was recorded, as for storage not yet activated or not on S3.

  - `status: BetaPendingConfigurationExternalStorageStatus or BetaAvailableExternalStorageStatus or BetaActiveExternalStorageStatus or BetaDrainingExternalStorageStatus`

    - `BetaPendingConfigurationExternalStorageStatus object`

      The storage isn't verified yet.

      - `type: "pending_configuration"`

        default: pending_configuration

    - `BetaAvailableExternalStorageStatus object`

      The storage is verified, no Workspace has it attached, and Anthropic doesn't use
      the bucket.

      - `type: "available"`

        default: available

      - `healthy: boolean`

        Whether the bucket passed its latest recorded check. It can stay `true` after the bucket stops working, so don't use it for monitoring.

      - `last_checked_at: string`

        When the bucket's latest recorded check ran, in RFC 3339.

        format: date-time

    - `BetaActiveExternalStorageStatus object`

      At least one Workspace has the storage attached.

      - `type: "active"`

        default: active

      - `healthy: boolean`

        Whether the bucket passed its latest recorded check. It can stay `true` after the bucket stops working, so don't use it for monitoring.

      - `last_checked_at: string`

        When the bucket's latest recorded check ran, in RFC 3339.

        format: date-time

    - `BetaDrainingExternalStorageStatus object`

      No Workspace has the storage attached. A Workspace can attach it again, unless
      `removal_started` is true.

      - `type: "draining"`

        default: draining

      - `healthy: boolean`

        Whether the bucket passed its latest recorded check. It can stay `true` after the bucket stops working, so don't use it for monitoring.

      - `last_checked_at: string`

        When the bucket's latest recorded check ran, in RFC 3339.

        format: date-time

      - `removal_started: boolean`

        True once a delete has started removing this storage, which can't be undone. It then can't be attached, and another delete finishes the removal.

        default: false

  - `updated_at: string`

    format: date-time

  - `user_profile_id: string or null`

    The user profile the storage is bound to, or null.

#### Errors

Any method can also return the general [HTTP errors](https://platform.claude.com/docs/en/api/errors?sdk=http).

Each code below is the value of `error.details.error_code` in the response body.

- `invalid_storage_arn` (HTTP status 400)

  On Claude Platform on AWS, the External Storage ID in the request is neither a bucket ARN nor an `estrg_` ID, or is the `estrg_` ID of AWS storage. Name AWS storage by its bucket ARN, `arn:<partition>:s3:::<bucket_name>`, which responses return as its `id`.

#### Example

```bash
curl https://api.anthropic.com/v1/organizations/external_storage/$EXTERNAL_STORAGE_ID \
    -H 'anthropic-version: 2026-10-21' \
    -H 'anthropic-beta: efs-2026-10-01' \
    -H "Authorization: Bearer $ANTHROPIC_API_KEY"
```

##### Response (200)

```json
{
  "id": "estrg_01SDCCSbTxrXDpWc1phhtcfK",
  "created_at": "2024-10-30T23:58:27.427722Z",
  "display_name": "display_name",
  "provider_config": {
    "account_id": "111122223333",
    "bucket_name": "acme-safety-retention",
    "region": "us-east-1",
    "type": "aws"
  },
  "setup_template_version": "2",
  "status": {
    "type": "pending_configuration"
  },
  "type": "external_storage",
  "updated_at": "2024-10-30T23:58:27.427722Z",
  "user_profile_id": "uprof_01SDCCSbTxrXDpWc1phhtcfK"
}
```

#### Example (Claude Platform on AWS)

```bash
curl https://aws-external-anthropic.$AWS_REGION.api.aws/v1/organizations/external_storage/$EXTERNAL_STORAGE_ID \
    -H 'anthropic-version: 2026-10-21' \
    -H 'anthropic-beta: efs-2026-10-01' \
    --aws-sigv4 "aws:amz:$AWS_REGION:aws-external-anthropic" \
    --user "$AWS_ACCESS_KEY_ID:$AWS_SECRET_ACCESS_KEY" \
    -H "x-amz-security-token: $AWS_SESSION_TOKEN" \
    -H "anthropic-workspace-id: $ANTHROPIC_AWS_WORKSPACE_ID"
```

### Update External Storage

**POST** `/v1/organizations/external_storage/{external_storage_id}`

Rename External Storage or clear its name, in any status.

#### Path parameters

- `external_storage_id: string`

  The External Storage ID, which starts with `estrg_`. Through Claude Platform on AWS, storage whose `provider_config.type` is `aws` has its bucket ARN as its ID instead: `arn:<partition>:s3:::<bucket_name>`, where `<partition>` is the partition of the bucket's region.

#### Headers

- `"anthropic-version": optional string`

  The version of the Claude API you want to use.

  Read more about versioning and our version history [here](https://platform.claude.com/docs/en/api/versioning?sdk=http).

- `"anthropic-beta": array of AnthropicBeta`

  This endpoint is in beta: requests must send `efs-2026-10-01` in this header.

  - `string`

  - `"computer-use-2024-10-22"`

  - `"computer-use-2025-01-24"`

  - `"output-128k-2025-02-19"`

  - `"mcp-client-2025-04-04"`

  - `"mcp-client-2025-11-20"`

  - `"dev-full-thinking-2025-05-14"`

  - `"interleaved-thinking-2025-05-14"`

  - `"code-execution-2025-05-22"`

  - `"context-1m-2025-08-07"`

  - `"context-management-2025-06-27"`

  - `"model-context-window-exceeded-2025-08-26"`

  - `"fast-mode-2026-02-01"`

  - `"output-300k-2026-03-24"`

  - `"user-profiles-2026-03-24"`

  - `"user-profiles-2026-08-18"`

  - `"user-profiles-2026-09-04"`

  - `"advisor-tool-2026-03-01"`

  - `"managed-agents-2026-04-01"`

  - `"dreaming-2026-04-21"`

  - `"thinking-token-count-2026-05-13"`

  - `"server-side-fallback-2026-06-01"`

  - `"server-side-fallback-2026-07-01"`

  - `"fallback-credit-2026-06-01"`

  - `"fallback-credit-2026-07-01"`

  - `"agent-memory-2026-07-22"`

  - `"mid-conversation-tool-changes-2026-07-01"`

  - `"compact-2026-01-12"`

  - `"computer-use-2025-11-24"`

  - `"mcp-tunnels-2026-06-22"`

  - `"structured-outputs-2025-11-13"`

  - `"task-budgets-2026-03-13"`

  - `"thinking-display-updates-2026-08-18"`

  - `"mid-conversation-output-config-2026-07-01"`

  - `"thinking-binding-controls-2026-08-01"`

  - `"mid-conversation-system-clear-at-2026-08-21"`

  - `"compact-2026-09-04"`

  - `"inline-tools-2026-09-15"`

  - `"mcp-client-2026-09-15"`

  - `"ce-plugins-2026-09-01"`

  - `"spend-limit-reads-2026-09-26"`

  - `"telemetry-destinations-2026-08-11"`

  - `"webhooks-2026-10-07"`

  - `"admin-user-sign-out-2026-10-08"`

  - `"message-threads-2026-08-12"`

  - `"analytics-usage-cost-2026-08-24"`

  - `"experimental-claude-tag-2026-10-21"`

  - `"admin-ip-allowlist-2026-10-22"`

  - `"ce-claude-code-managed-settings-2026-10-06"`

  - `"ce-connectors-2026-09-16"`

  - `"ce-project-tags-2026-10-09"`

  - `"efs-2026-10-01"`

  - `"google-managed-data-controls-2026-09-01"`

  - `"mcp-client-2026-11-21"`

  - `"platform-efs-attestation-2026-11-05"`

  - `"resumption-2026-10-08"`

  - `"thinking-display-titles-2026-12-01"`

  - `"user-profiles-billing-2026-10-01"`

#### Body parameters

- `display_name: string or null`

  Human-friendly display name; null clears it.

  minLength: 1, maxLength: 255

#### Returns

- `BetaExternalStorage object`

  A storage bucket in the organization's own cloud account. Anthropic writes
  inference data to it from each Workspace it is attached to.

  - `type: "external_storage"`

    default: external_storage

  - `id: string`

    The External Storage ID, which starts with `estrg_`. Through Claude Platform on AWS, storage whose `provider_config.type` is `aws` has its bucket ARN as its ID instead: `arn:<partition>:s3:::<bucket_name>`, where `<partition>` is the partition of the bucket's region.

  - `created_at: string`

    format: date-time

  - `display_name: string or null`

    Human-friendly display name. Null if none was set.

  - `provider_config: BetaAWSExternalStorageConfig or BetaGCPExternalStorageConfig`

    - `BetaAWSExternalStorageConfig object`

      An Amazon S3 bucket.

      - `type: "aws"`

        default: aws

      - `account_id: string`

        12-digit ID of the AWS account that owns the bucket.

      - `bucket_name: string`

        The bucket's name, without `s3://`.

      - `region: string`

        The bucket's AWS region.

    - `BetaGCPExternalStorageConfig object`

      A Google Cloud Storage bucket.

      - `type: "gcp"`

        default: gcp

      - `bucket_name: string`

        The bucket's name, without `gs://`.

      - `project_number: string`

        Number of the Google Cloud project that holds the bucket.

      - `region: string`

        The bucket's Google Cloud region.

  - `setup_template_version: string or null`

    The version of Anthropic's setup template whose IAM role names this storage was found to use at activation. Null if no version was recorded, as for storage not yet activated or not on S3.

  - `status: BetaPendingConfigurationExternalStorageStatus or BetaAvailableExternalStorageStatus or BetaActiveExternalStorageStatus or BetaDrainingExternalStorageStatus`

    - `BetaPendingConfigurationExternalStorageStatus object`

      The storage isn't verified yet.

      - `type: "pending_configuration"`

        default: pending_configuration

    - `BetaAvailableExternalStorageStatus object`

      The storage is verified, no Workspace has it attached, and Anthropic doesn't use
      the bucket.

      - `type: "available"`

        default: available

      - `healthy: boolean`

        Whether the bucket passed its latest recorded check. It can stay `true` after the bucket stops working, so don't use it for monitoring.

      - `last_checked_at: string`

        When the bucket's latest recorded check ran, in RFC 3339.

        format: date-time

    - `BetaActiveExternalStorageStatus object`

      At least one Workspace has the storage attached.

      - `type: "active"`

        default: active

      - `healthy: boolean`

        Whether the bucket passed its latest recorded check. It can stay `true` after the bucket stops working, so don't use it for monitoring.

      - `last_checked_at: string`

        When the bucket's latest recorded check ran, in RFC 3339.

        format: date-time

    - `BetaDrainingExternalStorageStatus object`

      No Workspace has the storage attached. A Workspace can attach it again, unless
      `removal_started` is true.

      - `type: "draining"`

        default: draining

      - `healthy: boolean`

        Whether the bucket passed its latest recorded check. It can stay `true` after the bucket stops working, so don't use it for monitoring.

      - `last_checked_at: string`

        When the bucket's latest recorded check ran, in RFC 3339.

        format: date-time

      - `removal_started: boolean`

        True once a delete has started removing this storage, which can't be undone. It then can't be attached, and another delete finishes the removal.

        default: false

  - `updated_at: string`

    format: date-time

  - `user_profile_id: string or null`

    The user profile the storage is bound to, or null.

#### Errors

Any method can also return the general [HTTP errors](https://platform.claude.com/docs/en/api/errors?sdk=http).

Each code below is the value of `error.details.error_code` in the response body.

- `invalid_storage_arn` (HTTP status 400)

  On Claude Platform on AWS, the External Storage ID in the request is neither a bucket ARN nor an `estrg_` ID, or is the `estrg_` ID of AWS storage. Name AWS storage by its bucket ARN, `arn:<partition>:s3:::<bucket_name>`, which responses return as its `id`.

- `sandbox_egress_restricted` (HTTP status 403)

  The request came from a Claude sandbox with restricted network access, which is not allowed to make this request. Send it from outside the sandbox, or from a sandbox with unrestricted network access.

#### Example

```bash
curl https://api.anthropic.com/v1/organizations/external_storage/$EXTERNAL_STORAGE_ID \
    -H 'Content-Type: application/json' \
    -H 'anthropic-version: 2026-10-21' \
    -H 'anthropic-beta: efs-2026-10-01' \
    -H "Authorization: Bearer $ANTHROPIC_API_KEY" \
    -d '{
          "display_name": "x"
        }'
```

##### Response (200)

```json
{
  "id": "estrg_01SDCCSbTxrXDpWc1phhtcfK",
  "created_at": "2024-10-30T23:58:27.427722Z",
  "display_name": "display_name",
  "provider_config": {
    "account_id": "111122223333",
    "bucket_name": "acme-safety-retention",
    "region": "us-east-1",
    "type": "aws"
  },
  "setup_template_version": "2",
  "status": {
    "type": "pending_configuration"
  },
  "type": "external_storage",
  "updated_at": "2024-10-30T23:58:27.427722Z",
  "user_profile_id": "uprof_01SDCCSbTxrXDpWc1phhtcfK"
}
```

#### Example (Claude Platform on AWS)

```bash
curl https://aws-external-anthropic.$AWS_REGION.api.aws/v1/organizations/external_storage/$EXTERNAL_STORAGE_ID \
    -H 'Content-Type: application/json' \
    -H 'anthropic-version: 2026-10-21' \
    -H 'anthropic-beta: efs-2026-10-01' \
    --aws-sigv4 "aws:amz:$AWS_REGION:aws-external-anthropic" \
    --user "$AWS_ACCESS_KEY_ID:$AWS_SECRET_ACCESS_KEY" \
    -H "x-amz-security-token: $AWS_SESSION_TOKEN" \
    -H "anthropic-workspace-id: $ANTHROPIC_AWS_WORKSPACE_ID" \
    -d '{
          "display_name": "x"
        }'
```

### Delete External Storage

**DELETE** `/v1/organizations/external_storage/{external_storage_id}`

Delete External Storage. Storage that is pending configuration, available, or active
but never attached is deleted at once, unless an Enterprise Frontier Safeguards workspace
policy lists it. Other storage gets a 400 that says what to do next. On `draining`
storage that 400 can mean this delete started a removal that can't be undone. To check,
get the storage: if `status.removal_started` is true, delete it again later to finish.

#### Path parameters

- `external_storage_id: string`

  The External Storage ID, which starts with `estrg_`. Through Claude Platform on AWS, storage whose `provider_config.type` is `aws` has its bucket ARN as its ID instead: `arn:<partition>:s3:::<bucket_name>`, where `<partition>` is the partition of the bucket's region.

#### Headers

- `"anthropic-version": optional string`

  The version of the Claude API you want to use.

  Read more about versioning and our version history [here](https://platform.claude.com/docs/en/api/versioning?sdk=http).

- `"anthropic-beta": array of AnthropicBeta`

  This endpoint is in beta: requests must send `efs-2026-10-01` in this header.

  - `string`

  - `"computer-use-2024-10-22"`

  - `"computer-use-2025-01-24"`

  - `"output-128k-2025-02-19"`

  - `"mcp-client-2025-04-04"`

  - `"mcp-client-2025-11-20"`

  - `"dev-full-thinking-2025-05-14"`

  - `"interleaved-thinking-2025-05-14"`

  - `"code-execution-2025-05-22"`

  - `"context-1m-2025-08-07"`

  - `"context-management-2025-06-27"`

  - `"model-context-window-exceeded-2025-08-26"`

  - `"fast-mode-2026-02-01"`

  - `"output-300k-2026-03-24"`

  - `"user-profiles-2026-03-24"`

  - `"user-profiles-2026-08-18"`

  - `"user-profiles-2026-09-04"`

  - `"advisor-tool-2026-03-01"`

  - `"managed-agents-2026-04-01"`

  - `"dreaming-2026-04-21"`

  - `"thinking-token-count-2026-05-13"`

  - `"server-side-fallback-2026-06-01"`

  - `"server-side-fallback-2026-07-01"`

  - `"fallback-credit-2026-06-01"`

  - `"fallback-credit-2026-07-01"`

  - `"agent-memory-2026-07-22"`

  - `"mid-conversation-tool-changes-2026-07-01"`

  - `"compact-2026-01-12"`

  - `"computer-use-2025-11-24"`

  - `"mcp-tunnels-2026-06-22"`

  - `"structured-outputs-2025-11-13"`

  - `"task-budgets-2026-03-13"`

  - `"thinking-display-updates-2026-08-18"`

  - `"mid-conversation-output-config-2026-07-01"`

  - `"thinking-binding-controls-2026-08-01"`

  - `"mid-conversation-system-clear-at-2026-08-21"`

  - `"compact-2026-09-04"`

  - `"inline-tools-2026-09-15"`

  - `"mcp-client-2026-09-15"`

  - `"ce-plugins-2026-09-01"`

  - `"spend-limit-reads-2026-09-26"`

  - `"telemetry-destinations-2026-08-11"`

  - `"webhooks-2026-10-07"`

  - `"admin-user-sign-out-2026-10-08"`

  - `"message-threads-2026-08-12"`

  - `"analytics-usage-cost-2026-08-24"`

  - `"experimental-claude-tag-2026-10-21"`

  - `"admin-ip-allowlist-2026-10-22"`

  - `"ce-claude-code-managed-settings-2026-10-06"`

  - `"ce-connectors-2026-09-16"`

  - `"ce-project-tags-2026-10-09"`

  - `"efs-2026-10-01"`

  - `"google-managed-data-controls-2026-09-01"`

  - `"mcp-client-2026-11-21"`

  - `"platform-efs-attestation-2026-11-05"`

  - `"resumption-2026-10-08"`

  - `"thinking-display-titles-2026-12-01"`

  - `"user-profiles-billing-2026-10-01"`

#### Returns

- `BetaDeletedExternalStorage object`

  - `type: "external_storage_deleted"`

    default: external_storage_deleted

  - `external_storage_id: string`

    The External Storage ID, which starts with `estrg_`. Through Claude Platform on AWS, storage whose `provider_config.type` is `aws` has its bucket ARN as its ID instead: `arn:<partition>:s3:::<bucket_name>`, where `<partition>` is the partition of the bucket's region.

  - `id: string`

    **Deprecated**: Use `external_storage_id` instead; `id` always has the same value.

    The External Storage ID, which starts with `estrg_`. Through Claude Platform on AWS, storage whose `provider_config.type` is `aws` has its bucket ARN as its ID instead: `arn:<partition>:s3:::<bucket_name>`, where `<partition>` is the partition of the bucket's region.

#### Errors

Any method can also return the general [HTTP errors](https://platform.claude.com/docs/en/api/errors?sdk=http).

Each code below is the value of `error.details.error_code` in the response body.

- `external_storage_in_use` (HTTP status 400)

  The External Storage is `active` or `draining`, so this delete didn't erase it. The message says what to do next. On `draining` storage this delete may have started a removal that can't be undone: get the storage and read `status.removal_started`.

- `external_storage_in_workspace_policy` (HTTP status 400)

  The External Storage can't be deleted while an Enterprise Frontier Safeguards workspace policy lists it as allowed storage.

- `invalid_storage_arn` (HTTP status 400)

  On Claude Platform on AWS, the External Storage ID in the request is neither a bucket ARN nor an `estrg_` ID, or is the `estrg_` ID of AWS storage. Name AWS storage by its bucket ARN, `arn:<partition>:s3:::<bucket_name>`, which responses return as its `id`.

- `sandbox_egress_restricted` (HTTP status 403)

  The request came from a Claude sandbox with restricted network access, which is not allowed to make this request. Send it from outside the sandbox, or from a sandbox with unrestricted network access.

#### Example

```bash
curl https://api.anthropic.com/v1/organizations/external_storage/$EXTERNAL_STORAGE_ID \
    -X DELETE \
    -H 'anthropic-version: 2026-10-21' \
    -H 'anthropic-beta: efs-2026-10-01' \
    -H "Authorization: Bearer $ANTHROPIC_API_KEY"
```

##### Response (200)

```json
{
  "id": "estrg_01SDCCSbTxrXDpWc1phhtcfK",
  "external_storage_id": "estrg_01SDCCSbTxrXDpWc1phhtcfK",
  "type": "external_storage_deleted"
}
```

#### Example (Claude Platform on AWS)

```bash
curl https://aws-external-anthropic.$AWS_REGION.api.aws/v1/organizations/external_storage/$EXTERNAL_STORAGE_ID \
    -X DELETE \
    -H 'anthropic-version: 2026-10-21' \
    -H 'anthropic-beta: efs-2026-10-01' \
    --aws-sigv4 "aws:amz:$AWS_REGION:aws-external-anthropic" \
    --user "$AWS_ACCESS_KEY_ID:$AWS_SECRET_ACCESS_KEY" \
    -H "x-amz-security-token: $AWS_SESSION_TOKEN" \
    -H "anthropic-workspace-id: $ANTHROPIC_AWS_WORKSPACE_ID"
```

### Activate External Storage

**POST** `/v1/organizations/external_storage/{external_storage_id}/activate`

Verify pending External Storage and make it available. Storage that is
already available, active or draining comes back unchanged, without any
check.

#### Path parameters

- `external_storage_id: string`

  The External Storage ID, which starts with `estrg_`. Through Claude Platform on AWS, storage whose `provider_config.type` is `aws` has its bucket ARN as its ID instead: `arn:<partition>:s3:::<bucket_name>`, where `<partition>` is the partition of the bucket's region.

#### Headers

- `"anthropic-version": optional string`

  The version of the Claude API you want to use.

  Read more about versioning and our version history [here](https://platform.claude.com/docs/en/api/versioning?sdk=http).

- `"anthropic-beta": array of AnthropicBeta`

  This endpoint is in beta: requests must send `efs-2026-10-01` in this header.

  - `string`

  - `"computer-use-2024-10-22"`

  - `"computer-use-2025-01-24"`

  - `"output-128k-2025-02-19"`

  - `"mcp-client-2025-04-04"`

  - `"mcp-client-2025-11-20"`

  - `"dev-full-thinking-2025-05-14"`

  - `"interleaved-thinking-2025-05-14"`

  - `"code-execution-2025-05-22"`

  - `"context-1m-2025-08-07"`

  - `"context-management-2025-06-27"`

  - `"model-context-window-exceeded-2025-08-26"`

  - `"fast-mode-2026-02-01"`

  - `"output-300k-2026-03-24"`

  - `"user-profiles-2026-03-24"`

  - `"user-profiles-2026-08-18"`

  - `"user-profiles-2026-09-04"`

  - `"advisor-tool-2026-03-01"`

  - `"managed-agents-2026-04-01"`

  - `"dreaming-2026-04-21"`

  - `"thinking-token-count-2026-05-13"`

  - `"server-side-fallback-2026-06-01"`

  - `"server-side-fallback-2026-07-01"`

  - `"fallback-credit-2026-06-01"`

  - `"fallback-credit-2026-07-01"`

  - `"agent-memory-2026-07-22"`

  - `"mid-conversation-tool-changes-2026-07-01"`

  - `"compact-2026-01-12"`

  - `"computer-use-2025-11-24"`

  - `"mcp-tunnels-2026-06-22"`

  - `"structured-outputs-2025-11-13"`

  - `"task-budgets-2026-03-13"`

  - `"thinking-display-updates-2026-08-18"`

  - `"mid-conversation-output-config-2026-07-01"`

  - `"thinking-binding-controls-2026-08-01"`

  - `"mid-conversation-system-clear-at-2026-08-21"`

  - `"compact-2026-09-04"`

  - `"inline-tools-2026-09-15"`

  - `"mcp-client-2026-09-15"`

  - `"ce-plugins-2026-09-01"`

  - `"spend-limit-reads-2026-09-26"`

  - `"telemetry-destinations-2026-08-11"`

  - `"webhooks-2026-10-07"`

  - `"admin-user-sign-out-2026-10-08"`

  - `"message-threads-2026-08-12"`

  - `"analytics-usage-cost-2026-08-24"`

  - `"experimental-claude-tag-2026-10-21"`

  - `"admin-ip-allowlist-2026-10-22"`

  - `"ce-claude-code-managed-settings-2026-10-06"`

  - `"ce-connectors-2026-09-16"`

  - `"ce-project-tags-2026-10-09"`

  - `"efs-2026-10-01"`

  - `"google-managed-data-controls-2026-09-01"`

  - `"mcp-client-2026-11-21"`

  - `"platform-efs-attestation-2026-11-05"`

  - `"resumption-2026-10-08"`

  - `"thinking-display-titles-2026-12-01"`

  - `"user-profiles-billing-2026-10-01"`

#### Returns

- `BetaExternalStorage object`

  A storage bucket in the organization's own cloud account. Anthropic writes
  inference data to it from each Workspace it is attached to.

  - `type: "external_storage"`

    default: external_storage

  - `id: string`

    The External Storage ID, which starts with `estrg_`. Through Claude Platform on AWS, storage whose `provider_config.type` is `aws` has its bucket ARN as its ID instead: `arn:<partition>:s3:::<bucket_name>`, where `<partition>` is the partition of the bucket's region.

  - `created_at: string`

    format: date-time

  - `display_name: string or null`

    Human-friendly display name. Null if none was set.

  - `provider_config: BetaAWSExternalStorageConfig or BetaGCPExternalStorageConfig`

    - `BetaAWSExternalStorageConfig object`

      An Amazon S3 bucket.

      - `type: "aws"`

        default: aws

      - `account_id: string`

        12-digit ID of the AWS account that owns the bucket.

      - `bucket_name: string`

        The bucket's name, without `s3://`.

      - `region: string`

        The bucket's AWS region.

    - `BetaGCPExternalStorageConfig object`

      A Google Cloud Storage bucket.

      - `type: "gcp"`

        default: gcp

      - `bucket_name: string`

        The bucket's name, without `gs://`.

      - `project_number: string`

        Number of the Google Cloud project that holds the bucket.

      - `region: string`

        The bucket's Google Cloud region.

  - `setup_template_version: string or null`

    The version of Anthropic's setup template whose IAM role names this storage was found to use at activation. Null if no version was recorded, as for storage not yet activated or not on S3.

  - `status: BetaPendingConfigurationExternalStorageStatus or BetaAvailableExternalStorageStatus or BetaActiveExternalStorageStatus or BetaDrainingExternalStorageStatus`

    - `BetaPendingConfigurationExternalStorageStatus object`

      The storage isn't verified yet.

      - `type: "pending_configuration"`

        default: pending_configuration

    - `BetaAvailableExternalStorageStatus object`

      The storage is verified, no Workspace has it attached, and Anthropic doesn't use
      the bucket.

      - `type: "available"`

        default: available

      - `healthy: boolean`

        Whether the bucket passed its latest recorded check. It can stay `true` after the bucket stops working, so don't use it for monitoring.

      - `last_checked_at: string`

        When the bucket's latest recorded check ran, in RFC 3339.

        format: date-time

    - `BetaActiveExternalStorageStatus object`

      At least one Workspace has the storage attached.

      - `type: "active"`

        default: active

      - `healthy: boolean`

        Whether the bucket passed its latest recorded check. It can stay `true` after the bucket stops working, so don't use it for monitoring.

      - `last_checked_at: string`

        When the bucket's latest recorded check ran, in RFC 3339.

        format: date-time

    - `BetaDrainingExternalStorageStatus object`

      No Workspace has the storage attached. A Workspace can attach it again, unless
      `removal_started` is true.

      - `type: "draining"`

        default: draining

      - `healthy: boolean`

        Whether the bucket passed its latest recorded check. It can stay `true` after the bucket stops working, so don't use it for monitoring.

      - `last_checked_at: string`

        When the bucket's latest recorded check ran, in RFC 3339.

        format: date-time

      - `removal_started: boolean`

        True once a delete has started removing this storage, which can't be undone. It then can't be attached, and another delete finishes the removal.

        default: false

  - `updated_at: string`

    format: date-time

  - `user_profile_id: string or null`

    The user profile the storage is bound to, or null.

#### Errors

Any method can also return the general [HTTP errors](https://platform.claude.com/docs/en/api/errors?sdk=http).

Each code below is the value of `error.details.error_code` in the response body.

- `grant_required` (HTTP status 400)

  Anthropic has not approved External Storage for the organization, for the Workspace or, for storage bound to a user profile, for that user profile. Contact your Anthropic account team.

- `invalid_storage_arn` (HTTP status 400)

  On Claude Platform on AWS, the External Storage ID in the request is neither a bucket ARN nor an `estrg_` ID, or is the `estrg_` ID of AWS storage. Name AWS storage by its bucket ARN, `arn:<partition>:s3:::<bucket_name>`, which responses return as its `id`.

- `organization_not_eligible` (HTTP status 400)

  The feature isn't offered to this organization. The error's `message` names the kind of organization or, when it names none, says to contact your Anthropic account team.

- `provider_not_allowed` (HTTP status 400)

  The request can't use External Storage on this cloud provider. The error's message says why.

- `storage_verification_failed` (HTTP status 400)

  The External Storage failed verification, so the request changed nothing. `failed_checks` lists what to fix.

- `user_profile_not_found` (HTTP status 400)

  The request depends on a user profile that does not exist in the organization or is no longer active. The request either names this user profile by ID, or names a resource, such as an External Key, that is bound to it.

- `sandbox_egress_restricted` (HTTP status 403)

  The request came from a Claude sandbox with restricted network access, which is not allowed to make this request. Send it from outside the sandbox, or from a sandbox with unrestricted network access.

- `authorization_check_unavailable` (HTTP status 503)

  One of the organization's approvals from Anthropic could not be read right now, so nothing was done. Retry, after the `Retry-After` delay if the response gives one.

#### Example

```bash
curl https://api.anthropic.com/v1/organizations/external_storage/$EXTERNAL_STORAGE_ID/activate \
    -X POST \
    -H 'Content-Length: 0' \
    -H 'anthropic-version: 2026-10-21' \
    -H 'anthropic-beta: efs-2026-10-01' \
    -H "Authorization: Bearer $ANTHROPIC_API_KEY"
```

##### Response (200)

```json
{
  "id": "estrg_01SDCCSbTxrXDpWc1phhtcfK",
  "created_at": "2024-10-30T23:58:27.427722Z",
  "display_name": "display_name",
  "provider_config": {
    "account_id": "111122223333",
    "bucket_name": "acme-safety-retention",
    "region": "us-east-1",
    "type": "aws"
  },
  "setup_template_version": "2",
  "status": {
    "type": "pending_configuration"
  },
  "type": "external_storage",
  "updated_at": "2024-10-30T23:58:27.427722Z",
  "user_profile_id": "uprof_01SDCCSbTxrXDpWc1phhtcfK"
}
```

#### Example (Claude Platform on AWS)

```bash
curl https://aws-external-anthropic.$AWS_REGION.api.aws/v1/organizations/external_storage/$EXTERNAL_STORAGE_ID/activate \
    -X POST \
    -H 'anthropic-version: 2026-10-21' \
    -H 'anthropic-beta: efs-2026-10-01' \
    --aws-sigv4 "aws:amz:$AWS_REGION:aws-external-anthropic" \
    --user "$AWS_ACCESS_KEY_ID:$AWS_SECRET_ACCESS_KEY" \
    -H "x-amz-security-token: $AWS_SESSION_TOKEN" \
    -H "anthropic-workspace-id: $ANTHROPIC_AWS_WORKSPACE_ID"
```

## Organization › Providers › Google › Projects › Data Controls

### Get Google-Managed Project Data Controls

**GET** `/v1/organizations/providers/google/projects/{project_number}/data_controls`

Get a Google Cloud project's encryption keys and storage buckets for Claude on Google Cloud's Agent Platform, with each region's status.

Your organization must have proved that it owns the project.

#### Path parameters

- `project_number: string`

  The Google Cloud project's number, such as `123456789012`, not its project ID.

#### Headers

- `"anthropic-version": optional string`

  The version of the Claude API you want to use.

  Read more about versioning and our version history [here](https://platform.claude.com/docs/en/api/versioning?sdk=http).

- `"anthropic-beta": array of AnthropicBeta`

  This endpoint is in beta: requests must send `google-managed-data-controls-2026-09-01` in this header.

  - `string`

  - `"computer-use-2024-10-22"`

  - `"computer-use-2025-01-24"`

  - `"output-128k-2025-02-19"`

  - `"mcp-client-2025-04-04"`

  - `"mcp-client-2025-11-20"`

  - `"dev-full-thinking-2025-05-14"`

  - `"interleaved-thinking-2025-05-14"`

  - `"code-execution-2025-05-22"`

  - `"context-1m-2025-08-07"`

  - `"context-management-2025-06-27"`

  - `"model-context-window-exceeded-2025-08-26"`

  - `"fast-mode-2026-02-01"`

  - `"output-300k-2026-03-24"`

  - `"user-profiles-2026-03-24"`

  - `"user-profiles-2026-08-18"`

  - `"user-profiles-2026-09-04"`

  - `"advisor-tool-2026-03-01"`

  - `"managed-agents-2026-04-01"`

  - `"dreaming-2026-04-21"`

  - `"thinking-token-count-2026-05-13"`

  - `"server-side-fallback-2026-06-01"`

  - `"server-side-fallback-2026-07-01"`

  - `"fallback-credit-2026-06-01"`

  - `"fallback-credit-2026-07-01"`

  - `"agent-memory-2026-07-22"`

  - `"mid-conversation-tool-changes-2026-07-01"`

  - `"compact-2026-01-12"`

  - `"computer-use-2025-11-24"`

  - `"mcp-tunnels-2026-06-22"`

  - `"structured-outputs-2025-11-13"`

  - `"task-budgets-2026-03-13"`

  - `"thinking-display-updates-2026-08-18"`

  - `"mid-conversation-output-config-2026-07-01"`

  - `"thinking-binding-controls-2026-08-01"`

  - `"mid-conversation-system-clear-at-2026-08-21"`

  - `"compact-2026-09-04"`

  - `"inline-tools-2026-09-15"`

  - `"mcp-client-2026-09-15"`

  - `"ce-plugins-2026-09-01"`

  - `"spend-limit-reads-2026-09-26"`

  - `"telemetry-destinations-2026-08-11"`

  - `"webhooks-2026-10-07"`

  - `"admin-user-sign-out-2026-10-08"`

  - `"message-threads-2026-08-12"`

  - `"analytics-usage-cost-2026-08-24"`

  - `"experimental-claude-tag-2026-10-21"`

  - `"admin-ip-allowlist-2026-10-22"`

  - `"ce-claude-code-managed-settings-2026-10-06"`

  - `"ce-connectors-2026-09-16"`

  - `"ce-project-tags-2026-10-09"`

  - `"efs-2026-10-01"`

  - `"google-managed-data-controls-2026-09-01"`

  - `"mcp-client-2026-11-21"`

  - `"platform-efs-attestation-2026-11-05"`

  - `"resumption-2026-10-08"`

  - `"thinking-display-titles-2026-12-01"`

  - `"user-profiles-billing-2026-10-01"`

#### Returns

- `BetaGoogleManagedProjectDataControls object`

  A Google Cloud project's encryption key and storage bucket settings for Claude on Google Cloud's Agent Platform. Your organization has one of these objects for each Google Cloud project that it has proved it owns. You can read and update it, but not create or delete it. Keys and buckets are set for each region. A request's region depends on the Google endpoint it is sent to: `us` is the US multi-region endpoint and the regional endpoint of every location whose name starts with `us-`, `eu` is the EU multi-region endpoint and the regional endpoint of every location whose name starts with `europe-`, `sg` is the `asia-southeast1` regional endpoint, and `global` is the global endpoint, wherever Google serves the request. Anthropic may add regions.

  - `type: "google_managed_project_data_controls"`

    Object type. Always `google_managed_project_data_controls`.

    default: google_managed_project_data_controls

  - `cmek: BetaGoogleManagedProjectCMEKControl`

    The customer-managed encryption key control: the key in your Google Cloud KMS that is set for each region. It covers the project's requests that name no user profile, or a user profile that has no key of its own for the project.

    - `BetaGoogleManagedProjectCMEKDisabled object`

      The control is off and has no keys.

      - `type: "disabled"`

        default: disabled

      - `retired_keys: array of BetaGoogleManagedProjectRetiredKey`

        Keys that a region has retired, earliest `expires_at` first.

        - `expires_at: string`

          When this entry is removed, in RFC 3339 format.

          format: date-time

        - `external_key_id: string`

          The ID of the retired External Key (`ekey_...`).

        - `region: string`

          The code of the region that retired the key.

    - `BetaGoogleManagedProjectCMEKEnabled object`

      The control is on and has a key for at least one region.

      - `type: "enabled"`

        default: enabled

      - `external_key_ids: map[string]`

        The ID of the External Key configured for each region (`ekey_...`), keyed by region code. A region with no key is left out.

      - `retired_keys: array of BetaGoogleManagedProjectRetiredKey`

        Keys that a region has retired, earliest `expires_at` first.

        - `expires_at: string`

          When this entry is removed, in RFC 3339 format.

          format: date-time

        - `external_key_id: string`

          The ID of the retired External Key (`ekey_...`).

        - `region: string`

          The code of the region that retired the key.

      - `status: map[BetaGoogleManagedProjectCMEKRegionStatus]`

        Each region's status for the control, keyed by region code. A region that your organization is not offered may have no entry, and Anthropic may add regions.

        - `BetaGoogleManagedProjectCMEKRegionNotConfigured object`

          No key is set for this region.

          - `type: "not_configured"`

            default: not_configured

          - `effective_external_key_id: string or null`

            The ID of the External Key that the region applies now (`ekey_...`). While a replacement key is `pending` or `failed`, this is the previous key. `null` when the region applies no key.

        - `BetaGoogleManagedProjectCMEKRegionPending object`

          The region is validating the configured key, or the key has passed validation and the region has not started to apply it.

          - `type: "pending"`

            default: pending

          - `effective_external_key_id: string or null`

            The ID of the External Key that the region applies now (`ekey_...`). While a replacement key is `pending` or `failed`, this is the previous key. `null` when the region applies no key.

          - `error: string or null`

            Why the latest validation attempt failed. `null` when no attempt has failed.

        - `BetaGoogleManagedProjectCMEKRegionActive object`

          The configured key passed validation, and the region applies it.

          - `type: "active"`

            default: active

          - `effective_external_key_id: string or null`

            The ID of the External Key that the region applies now (`ekey_...`). While a replacement key is `pending` or `failed`, this is the previous key. `null` when the region applies no key.

          - `error: string or null`

            Why Google Cloud KMS refused the region's latest use of the key. `null` when the region has no refusal to report. A `null` does not mean that the key works.

          - `last_checked_at: string or null`

            When the region last got a successful answer from Google Cloud KMS for the key, in RFC 3339 format. `null` when it has none to report.

            format: date-time

          - `validated_at: string`

            When the status last became `active`, in RFC 3339 format.

            format: date-time

        - `BetaGoogleManagedProjectCMEKRegionFailed object`

          The region stopped retrying validation before the configured key passed. To restart validation, send the region a key again. It can be the same key.

          - `type: "failed"`

            default: failed

          - `effective_external_key_id: string or null`

            The ID of the External Key that the region applies now (`ekey_...`). While a replacement key is `pending` or `failed`, this is the previous key. `null` when the region applies no key.

          - `error: string`

            Why the region cannot use the configured key.

        - `BetaGoogleManagedProjectCMEKRegionSuspended object`

          Anthropic has withdrawn or paused its approval of customer-managed keys for this project, so the region does not apply the control.

          - `type: "suspended"`

            default: suspended

          - `effective_external_key_id: string or null`

            The ID of the External Key that the region applies now (`ekey_...`). While a replacement key is `pending` or `failed`, this is the previous key. `null` when the region applies no key.

  - `project_number: string`

    The number of the Google Cloud project that these controls belong to, in decimal.

  - `storage: BetaGoogleManagedProjectStorageControl`

    The customer-owned storage control: your Cloud Storage bucket that is set for each region. It covers the project's requests that name no user profile, or a user profile that has no bucket of its own for the project.

    - `BetaGoogleManagedProjectStorageDisabled object`

      The control is off and has no buckets.

      - `type: "disabled"`

        default: disabled

      - `retired_buckets: array of BetaGoogleManagedProjectRetiredBucket`

        Buckets that a region has retired, earliest `expires_at` first.

        - `bucket_name: string`

          The bucket's Cloud Storage name.

        - `expires_at: string`

          When this entry is removed, in RFC 3339 format.

          format: date-time

        - `project_number: string`

          The number of the Google Cloud project that holds the bucket, in decimal.

        - `region: string`

          The code of the region that retired the bucket.

    - `BetaGoogleManagedProjectStorageEnabled object`

      The control is on and has a bucket for at least one region.

      - `type: "enabled"`

        default: enabled

      - `buckets: map[BetaGoogleManagedProjectStorageBucket]`

        The bucket configured for each region, keyed by region code. A region with no bucket is left out.

        - `bucket_name: string`

          The bucket's Cloud Storage name.

        - `kms_key_name: string or null`

          The resource name of the Cloud KMS key that the bucket encrypts objects under by default. `null` until the region has confirmed the bucket, and when the bucket has no default key.

        - `location: string or null`

          The bucket's location, as Cloud Storage reports it. `null` until the region has confirmed the bucket.

        - `project_id: string or null`

          The ID of the project that holds the bucket. `null` until the region has confirmed the bucket.

        - `project_number: string`

          The number of the Google Cloud project that holds the bucket, in decimal.

      - `retired_buckets: array of BetaGoogleManagedProjectRetiredBucket`

        Buckets that a region has retired, earliest `expires_at` first.

        - `bucket_name: string`

          The bucket's Cloud Storage name.

        - `expires_at: string`

          When this entry is removed, in RFC 3339 format.

          format: date-time

        - `project_number: string`

          The number of the Google Cloud project that holds the bucket, in decimal.

        - `region: string`

          The code of the region that retired the bucket.

      - `status: map[BetaGoogleManagedProjectStorageRegionStatus]`

        Each region's status for the control, keyed by region code. A region that your organization is not offered may have no entry, and Anthropic may add regions.

        - `BetaGoogleManagedProjectStorageRegionNotConfigured object`

          No bucket is set for this region.

          - `type: "not_configured"`

            default: not_configured

          - `effective_bucket: BetaGoogleManagedProjectEffectiveBucket or null`

            The bucket that the region applies now. While a replacement bucket is `pending` or `failed`, this is the previous bucket. `null` when the region applies no bucket.

            - `bucket_name: string`

              The bucket's Cloud Storage name.

            - `project_number: string`

              The number of the Google Cloud project that holds the bucket, in decimal.

        - `BetaGoogleManagedProjectStorageRegionPending object`

          The region is verifying the configured bucket.

          - `type: "pending"`

            default: pending

          - `effective_bucket: BetaGoogleManagedProjectEffectiveBucket or null`

            The bucket that the region applies now. While a replacement bucket is `pending` or `failed`, this is the previous bucket. `null` when the region applies no bucket.

          - `failed_checks: array of BetaGoogleManagedProjectStorageFailedCheck`

            The checks that the latest reported verification attempt failed. Empty when none has failed.

            - `check: "bucket_settings" or "deletion_policy" or "encryption" or 8 more`

              Which check failed, such as `label_mismatch` or `grant_mismatch`. Anthropic may add values.

              - `"bucket_settings"`

              - `"deletion_policy"`

              - `"encryption"`

              - `"grant_mismatch"`

              - `"kms_key_refused"`

              - `"label_mismatch"`

              - `"lifecycle_rules"`

              - `"location_mismatch"`

              - `"probe_failed"`

              - `"project_not_verified"`

              - `"versioning"`

            - `message: string`

              What failed and, where you can fix it, what to change.

            - `role: "ingest" or "maintenance" or "media_erasure" or 2 more or null`

              On a check about one of the accounts that Anthropic uses to reach the bucket, that account's kind of access, such as `ingest`. `null` on any other check. Anthropic may add values.

              - `"ingest"`

              - `"maintenance"`

              - `"media_erasure"`

              - `"read"`

              - `"verify"`

        - `BetaGoogleManagedProjectStorageRegionActive object`

          The configured bucket passed verification, and the region applies it.

          - `type: "active"`

            default: active

          - `effective_bucket: BetaGoogleManagedProjectEffectiveBucket or null`

            The bucket that the region applies now. While a replacement bucket is `pending` or `failed`, this is the previous bucket. `null` when the region applies no bucket.

          - `failed_checks: array of BetaGoogleManagedProjectStorageFailedCheck`

            The checks that the latest reported daily verification failed. Empty when it passed.

            - `check: "bucket_settings" or "deletion_policy" or "encryption" or 8 more`

              Which check failed, such as `label_mismatch` or `grant_mismatch`. Anthropic may add values.

            - `message: string`

              What failed and, where you can fix it, what to change.

            - `role: "ingest" or "maintenance" or "media_erasure" or 2 more or null`

              On a check about one of the accounts that Anthropic uses to reach the bucket, that account's kind of access, such as `ingest`. `null` on any other check. Anthropic may add values.

          - `validated_at: string`

            When the status last became `active`, in RFC 3339 format.

            format: date-time

        - `BetaGoogleManagedProjectStorageRegionFailed object`

          The region stopped retrying verification before the configured bucket passed. To restart verification, send the region a bucket again. It can be the same bucket.

          - `type: "failed"`

            default: failed

          - `effective_bucket: BetaGoogleManagedProjectEffectiveBucket or null`

            The bucket that the region applies now. While a replacement bucket is `pending` or `failed`, this is the previous bucket. `null` when the region applies no bucket.

          - `failed_checks: array of BetaGoogleManagedProjectStorageFailedCheck`

            The checks that the last reported verification attempt failed.

            - `check: "bucket_settings" or "deletion_policy" or "encryption" or 8 more`

              Which check failed, such as `label_mismatch` or `grant_mismatch`. Anthropic may add values.

            - `message: string`

              What failed and, where you can fix it, what to change.

            - `role: "ingest" or "maintenance" or "media_erasure" or 2 more or null`

              On a check about one of the accounts that Anthropic uses to reach the bucket, that account's kind of access, such as `ingest`. `null` on any other check. Anthropic may add values.

        - `BetaGoogleManagedProjectStorageRegionSuspended object`

          Anthropic has withdrawn or paused its approval of customer-owned storage for this project, so the region does not apply the control.

          - `type: "suspended"`

            default: suspended

          - `effective_bucket: BetaGoogleManagedProjectEffectiveBucket or null`

            The bucket that the region applies now. While a replacement bucket is `pending` or `failed`, this is the previous bucket. `null` when the region applies no bucket.

  - `updated_at: string`

    When an update last changed a control, or a region's status last changed, in RFC 3339 format. A region that starts or stops reading `suspended`, a change to `last_checked_at` alone, and the removal of a retired entry do not count.

    format: date-time

#### Example

```bash
curl https://api.anthropic.com/v1/organizations/providers/google/projects/$PROJECT_NUMBER/data_controls \
    -H 'anthropic-version: 2026-10-21' \
    -H 'anthropic-beta: google-managed-data-controls-2026-09-01' \
    -H "Authorization: Bearer $ANTHROPIC_API_KEY"
```

##### Response (200)

```json
{
  "cmek": {
    "retired_keys": [
      {
        "expires_at": "2019-12-27T18:11:19.117Z",
        "external_key_id": "ekey_01SDCCSbTxrXDpWc1phhtcfK",
        "region": "us"
      }
    ],
    "type": "disabled"
  },
  "project_number": "123456789012",
  "storage": {
    "retired_buckets": [
      {
        "bucket_name": "bucket_name",
        "expires_at": "2019-12-27T18:11:19.117Z",
        "project_number": "project_number",
        "region": "us"
      }
    ],
    "type": "disabled"
  },
  "type": "google_managed_project_data_controls",
  "updated_at": "2019-12-27T18:11:19.117Z"
}
```

### Update Google-Managed Project Data Controls

**POST** `/v1/organizations/providers/google/projects/{project_number}/data_controls`

Turn a control on or off, or change the key or bucket set for a region. Controls and regions that you leave out stay as they are.

Your organization must have proved that it owns the project. Only one organization at a time can have controls turned on for a project.

**Requires a credential that identifies a user or a service account**: an OAuth access token with the `org:admin` scope, or an organization-scoped API key that belongs to a user or service account whose organization role can update these controls. The `admin`, `owner` and `primary_owner` roles can. An Admin API key gets a `403` error.

#### Path parameters

- `project_number: string`

  The Google Cloud project's number, such as `123456789012`, not its project ID.

#### Headers

- `"anthropic-version": optional string`

  The version of the Claude API you want to use.

  Read more about versioning and our version history [here](https://platform.claude.com/docs/en/api/versioning?sdk=http).

- `"anthropic-beta": array of AnthropicBeta`

  This endpoint is in beta: requests must send `google-managed-data-controls-2026-09-01` in this header.

  - `string`

  - `"computer-use-2024-10-22"`

  - `"computer-use-2025-01-24"`

  - `"output-128k-2025-02-19"`

  - `"mcp-client-2025-04-04"`

  - `"mcp-client-2025-11-20"`

  - `"dev-full-thinking-2025-05-14"`

  - `"interleaved-thinking-2025-05-14"`

  - `"code-execution-2025-05-22"`

  - `"context-1m-2025-08-07"`

  - `"context-management-2025-06-27"`

  - `"model-context-window-exceeded-2025-08-26"`

  - `"fast-mode-2026-02-01"`

  - `"output-300k-2026-03-24"`

  - `"user-profiles-2026-03-24"`

  - `"user-profiles-2026-08-18"`

  - `"user-profiles-2026-09-04"`

  - `"advisor-tool-2026-03-01"`

  - `"managed-agents-2026-04-01"`

  - `"dreaming-2026-04-21"`

  - `"thinking-token-count-2026-05-13"`

  - `"server-side-fallback-2026-06-01"`

  - `"server-side-fallback-2026-07-01"`

  - `"fallback-credit-2026-06-01"`

  - `"fallback-credit-2026-07-01"`

  - `"agent-memory-2026-07-22"`

  - `"mid-conversation-tool-changes-2026-07-01"`

  - `"compact-2026-01-12"`

  - `"computer-use-2025-11-24"`

  - `"mcp-tunnels-2026-06-22"`

  - `"structured-outputs-2025-11-13"`

  - `"task-budgets-2026-03-13"`

  - `"thinking-display-updates-2026-08-18"`

  - `"mid-conversation-output-config-2026-07-01"`

  - `"thinking-binding-controls-2026-08-01"`

  - `"mid-conversation-system-clear-at-2026-08-21"`

  - `"compact-2026-09-04"`

  - `"inline-tools-2026-09-15"`

  - `"mcp-client-2026-09-15"`

  - `"ce-plugins-2026-09-01"`

  - `"spend-limit-reads-2026-09-26"`

  - `"telemetry-destinations-2026-08-11"`

  - `"webhooks-2026-10-07"`

  - `"admin-user-sign-out-2026-10-08"`

  - `"message-threads-2026-08-12"`

  - `"analytics-usage-cost-2026-08-24"`

  - `"experimental-claude-tag-2026-10-21"`

  - `"admin-ip-allowlist-2026-10-22"`

  - `"ce-claude-code-managed-settings-2026-10-06"`

  - `"ce-connectors-2026-09-16"`

  - `"ce-project-tags-2026-10-09"`

  - `"efs-2026-10-01"`

  - `"google-managed-data-controls-2026-09-01"`

  - `"mcp-client-2026-11-21"`

  - `"platform-efs-attestation-2026-11-05"`

  - `"resumption-2026-10-08"`

  - `"thinking-display-titles-2026-12-01"`

  - `"user-profiles-billing-2026-10-01"`

#### Body parameters

- `cmek: optional BetaGoogleManagedProjectCMEKControlParams`

  The customer-managed encryption key control. Leave it out to keep the control as it is. Send `cmek`, `storage`, or both.

  - `BetaGoogleManagedProjectCMEKDisabledParams object`

    Turns the control off and removes every region's key.

    - `type: "disabled"`

  - `BetaGoogleManagedProjectCMEKEnabledParams object`

    Turns the control on, or changes its keys while it is on.

    - `type: "enabled"`

    - `external_key_ids: optional map[string]`

      The External Key to use in each region, keyed by region code, such as `us` or `eu`. An External Key ID (`ekey_...`) sets that region's key, `null` removes it, and a region you leave out keeps its key. While the control is on, at least one region must have a key.

- `storage: optional BetaGoogleManagedProjectStorageControlParams`

  The customer-owned storage control. Leave it out to keep the control as it is. Send `cmek`, `storage`, or both.

  - `BetaGoogleManagedProjectStorageDisabledParams object`

    Turns the control off and removes every region's bucket.

    - `type: "disabled"`

  - `BetaGoogleManagedProjectStorageEnabledParams object`

    Turns the control on, or changes its buckets while it is on.

    - `type: "enabled"`

    - `buckets: optional map[BetaGoogleManagedProjectBucketReference]`

      The bucket to use in each region, keyed by region code, such as `us` or `eu`. An object with `project_number` and `bucket_name` sets that region's bucket, `null` removes it, and a region you leave out keeps its bucket. A bucket can serve only one region. While the control is on, at least one region must have a bucket.

      - `bucket_name: string`

        The bucket's Cloud Storage name.

      - `project_number: string`

        The number of the Google Cloud project that holds the bucket, in decimal.

#### Returns

- `BetaGoogleManagedProjectDataControls object`

  A Google Cloud project's encryption key and storage bucket settings for Claude on Google Cloud's Agent Platform. Your organization has one of these objects for each Google Cloud project that it has proved it owns. You can read and update it, but not create or delete it. Keys and buckets are set for each region. A request's region depends on the Google endpoint it is sent to: `us` is the US multi-region endpoint and the regional endpoint of every location whose name starts with `us-`, `eu` is the EU multi-region endpoint and the regional endpoint of every location whose name starts with `europe-`, `sg` is the `asia-southeast1` regional endpoint, and `global` is the global endpoint, wherever Google serves the request. Anthropic may add regions.

  - `type: "google_managed_project_data_controls"`

    Object type. Always `google_managed_project_data_controls`.

    default: google_managed_project_data_controls

  - `cmek: BetaGoogleManagedProjectCMEKControl`

    The customer-managed encryption key control: the key in your Google Cloud KMS that is set for each region. It covers the project's requests that name no user profile, or a user profile that has no key of its own for the project.

    - `BetaGoogleManagedProjectCMEKDisabled object`

      The control is off and has no keys.

      - `type: "disabled"`

        default: disabled

      - `retired_keys: array of BetaGoogleManagedProjectRetiredKey`

        Keys that a region has retired, earliest `expires_at` first.

        - `expires_at: string`

          When this entry is removed, in RFC 3339 format.

          format: date-time

        - `external_key_id: string`

          The ID of the retired External Key (`ekey_...`).

        - `region: string`

          The code of the region that retired the key.

    - `BetaGoogleManagedProjectCMEKEnabled object`

      The control is on and has a key for at least one region.

      - `type: "enabled"`

        default: enabled

      - `external_key_ids: map[string]`

        The ID of the External Key configured for each region (`ekey_...`), keyed by region code. A region with no key is left out.

      - `retired_keys: array of BetaGoogleManagedProjectRetiredKey`

        Keys that a region has retired, earliest `expires_at` first.

        - `expires_at: string`

          When this entry is removed, in RFC 3339 format.

          format: date-time

        - `external_key_id: string`

          The ID of the retired External Key (`ekey_...`).

        - `region: string`

          The code of the region that retired the key.

      - `status: map[BetaGoogleManagedProjectCMEKRegionStatus]`

        Each region's status for the control, keyed by region code. A region that your organization is not offered may have no entry, and Anthropic may add regions.

        - `BetaGoogleManagedProjectCMEKRegionNotConfigured object`

          No key is set for this region.

          - `type: "not_configured"`

            default: not_configured

          - `effective_external_key_id: string or null`

            The ID of the External Key that the region applies now (`ekey_...`). While a replacement key is `pending` or `failed`, this is the previous key. `null` when the region applies no key.

        - `BetaGoogleManagedProjectCMEKRegionPending object`

          The region is validating the configured key, or the key has passed validation and the region has not started to apply it.

          - `type: "pending"`

            default: pending

          - `effective_external_key_id: string or null`

            The ID of the External Key that the region applies now (`ekey_...`). While a replacement key is `pending` or `failed`, this is the previous key. `null` when the region applies no key.

          - `error: string or null`

            Why the latest validation attempt failed. `null` when no attempt has failed.

        - `BetaGoogleManagedProjectCMEKRegionActive object`

          The configured key passed validation, and the region applies it.

          - `type: "active"`

            default: active

          - `effective_external_key_id: string or null`

            The ID of the External Key that the region applies now (`ekey_...`). While a replacement key is `pending` or `failed`, this is the previous key. `null` when the region applies no key.

          - `error: string or null`

            Why Google Cloud KMS refused the region's latest use of the key. `null` when the region has no refusal to report. A `null` does not mean that the key works.

          - `last_checked_at: string or null`

            When the region last got a successful answer from Google Cloud KMS for the key, in RFC 3339 format. `null` when it has none to report.

            format: date-time

          - `validated_at: string`

            When the status last became `active`, in RFC 3339 format.

            format: date-time

        - `BetaGoogleManagedProjectCMEKRegionFailed object`

          The region stopped retrying validation before the configured key passed. To restart validation, send the region a key again. It can be the same key.

          - `type: "failed"`

            default: failed

          - `effective_external_key_id: string or null`

            The ID of the External Key that the region applies now (`ekey_...`). While a replacement key is `pending` or `failed`, this is the previous key. `null` when the region applies no key.

          - `error: string`

            Why the region cannot use the configured key.

        - `BetaGoogleManagedProjectCMEKRegionSuspended object`

          Anthropic has withdrawn or paused its approval of customer-managed keys for this project, so the region does not apply the control.

          - `type: "suspended"`

            default: suspended

          - `effective_external_key_id: string or null`

            The ID of the External Key that the region applies now (`ekey_...`). While a replacement key is `pending` or `failed`, this is the previous key. `null` when the region applies no key.

  - `project_number: string`

    The number of the Google Cloud project that these controls belong to, in decimal.

  - `storage: BetaGoogleManagedProjectStorageControl`

    The customer-owned storage control: your Cloud Storage bucket that is set for each region. It covers the project's requests that name no user profile, or a user profile that has no bucket of its own for the project.

    - `BetaGoogleManagedProjectStorageDisabled object`

      The control is off and has no buckets.

      - `type: "disabled"`

        default: disabled

      - `retired_buckets: array of BetaGoogleManagedProjectRetiredBucket`

        Buckets that a region has retired, earliest `expires_at` first.

        - `bucket_name: string`

          The bucket's Cloud Storage name.

        - `expires_at: string`

          When this entry is removed, in RFC 3339 format.

          format: date-time

        - `project_number: string`

          The number of the Google Cloud project that holds the bucket, in decimal.

        - `region: string`

          The code of the region that retired the bucket.

    - `BetaGoogleManagedProjectStorageEnabled object`

      The control is on and has a bucket for at least one region.

      - `type: "enabled"`

        default: enabled

      - `buckets: map[BetaGoogleManagedProjectStorageBucket]`

        The bucket configured for each region, keyed by region code. A region with no bucket is left out.

        - `bucket_name: string`

          The bucket's Cloud Storage name.

        - `kms_key_name: string or null`

          The resource name of the Cloud KMS key that the bucket encrypts objects under by default. `null` until the region has confirmed the bucket, and when the bucket has no default key.

        - `location: string or null`

          The bucket's location, as Cloud Storage reports it. `null` until the region has confirmed the bucket.

        - `project_id: string or null`

          The ID of the project that holds the bucket. `null` until the region has confirmed the bucket.

        - `project_number: string`

          The number of the Google Cloud project that holds the bucket, in decimal.

      - `retired_buckets: array of BetaGoogleManagedProjectRetiredBucket`

        Buckets that a region has retired, earliest `expires_at` first.

        - `bucket_name: string`

          The bucket's Cloud Storage name.

        - `expires_at: string`

          When this entry is removed, in RFC 3339 format.

          format: date-time

        - `project_number: string`

          The number of the Google Cloud project that holds the bucket, in decimal.

        - `region: string`

          The code of the region that retired the bucket.

      - `status: map[BetaGoogleManagedProjectStorageRegionStatus]`

        Each region's status for the control, keyed by region code. A region that your organization is not offered may have no entry, and Anthropic may add regions.

        - `BetaGoogleManagedProjectStorageRegionNotConfigured object`

          No bucket is set for this region.

          - `type: "not_configured"`

            default: not_configured

          - `effective_bucket: BetaGoogleManagedProjectEffectiveBucket or null`

            The bucket that the region applies now. While a replacement bucket is `pending` or `failed`, this is the previous bucket. `null` when the region applies no bucket.

            - `bucket_name: string`

              The bucket's Cloud Storage name.

            - `project_number: string`

              The number of the Google Cloud project that holds the bucket, in decimal.

        - `BetaGoogleManagedProjectStorageRegionPending object`

          The region is verifying the configured bucket.

          - `type: "pending"`

            default: pending

          - `effective_bucket: BetaGoogleManagedProjectEffectiveBucket or null`

            The bucket that the region applies now. While a replacement bucket is `pending` or `failed`, this is the previous bucket. `null` when the region applies no bucket.

          - `failed_checks: array of BetaGoogleManagedProjectStorageFailedCheck`

            The checks that the latest reported verification attempt failed. Empty when none has failed.

            - `check: "bucket_settings" or "deletion_policy" or "encryption" or 8 more`

              Which check failed, such as `label_mismatch` or `grant_mismatch`. Anthropic may add values.

              - `"bucket_settings"`

              - `"deletion_policy"`

              - `"encryption"`

              - `"grant_mismatch"`

              - `"kms_key_refused"`

              - `"label_mismatch"`

              - `"lifecycle_rules"`

              - `"location_mismatch"`

              - `"probe_failed"`

              - `"project_not_verified"`

              - `"versioning"`

            - `message: string`

              What failed and, where you can fix it, what to change.

            - `role: "ingest" or "maintenance" or "media_erasure" or 2 more or null`

              On a check about one of the accounts that Anthropic uses to reach the bucket, that account's kind of access, such as `ingest`. `null` on any other check. Anthropic may add values.

              - `"ingest"`

              - `"maintenance"`

              - `"media_erasure"`

              - `"read"`

              - `"verify"`

        - `BetaGoogleManagedProjectStorageRegionActive object`

          The configured bucket passed verification, and the region applies it.

          - `type: "active"`

            default: active

          - `effective_bucket: BetaGoogleManagedProjectEffectiveBucket or null`

            The bucket that the region applies now. While a replacement bucket is `pending` or `failed`, this is the previous bucket. `null` when the region applies no bucket.

          - `failed_checks: array of BetaGoogleManagedProjectStorageFailedCheck`

            The checks that the latest reported daily verification failed. Empty when it passed.

            - `check: "bucket_settings" or "deletion_policy" or "encryption" or 8 more`

              Which check failed, such as `label_mismatch` or `grant_mismatch`. Anthropic may add values.

            - `message: string`

              What failed and, where you can fix it, what to change.

            - `role: "ingest" or "maintenance" or "media_erasure" or 2 more or null`

              On a check about one of the accounts that Anthropic uses to reach the bucket, that account's kind of access, such as `ingest`. `null` on any other check. Anthropic may add values.

          - `validated_at: string`

            When the status last became `active`, in RFC 3339 format.

            format: date-time

        - `BetaGoogleManagedProjectStorageRegionFailed object`

          The region stopped retrying verification before the configured bucket passed. To restart verification, send the region a bucket again. It can be the same bucket.

          - `type: "failed"`

            default: failed

          - `effective_bucket: BetaGoogleManagedProjectEffectiveBucket or null`

            The bucket that the region applies now. While a replacement bucket is `pending` or `failed`, this is the previous bucket. `null` when the region applies no bucket.

          - `failed_checks: array of BetaGoogleManagedProjectStorageFailedCheck`

            The checks that the last reported verification attempt failed.

            - `check: "bucket_settings" or "deletion_policy" or "encryption" or 8 more`

              Which check failed, such as `label_mismatch` or `grant_mismatch`. Anthropic may add values.

            - `message: string`

              What failed and, where you can fix it, what to change.

            - `role: "ingest" or "maintenance" or "media_erasure" or 2 more or null`

              On a check about one of the accounts that Anthropic uses to reach the bucket, that account's kind of access, such as `ingest`. `null` on any other check. Anthropic may add values.

        - `BetaGoogleManagedProjectStorageRegionSuspended object`

          Anthropic has withdrawn or paused its approval of customer-owned storage for this project, so the region does not apply the control.

          - `type: "suspended"`

            default: suspended

          - `effective_bucket: BetaGoogleManagedProjectEffectiveBucket or null`

            The bucket that the region applies now. While a replacement bucket is `pending` or `failed`, this is the previous bucket. `null` when the region applies no bucket.

  - `updated_at: string`

    When an update last changed a control, or a region's status last changed, in RFC 3339 format. A region that starts or stops reading `suspended`, a change to `last_checked_at` alone, and the removal of a retired entry do not count.

    format: date-time

#### Errors

Any method can also return the general [HTTP errors](https://platform.claude.com/docs/en/api/errors?sdk=http).

Each code below is the value of `error.details.error_code` in the response body.

- `cmek_not_approved` (HTTP status 400)

  Anthropic has not approved customer-managed encryption keys for the organization, project or user profile this request applies to, or has paused or withdrawn its approval. If you did not expect this, contact Anthropic.

- `external_key_not_found` (HTTP status 400)

  The organization has no active External Key with this ID. The message names the field.

- `external_key_provider_mismatch` (HTTP status 400)

  The External Key is held by a key management service that this endpoint does not take. The message names the field and the service it takes.

- `gcp_project_not_verified` (HTTP status 400)

  The organization has not proved that it owns the Google Cloud project that holds the key or bucket. The message names the field.

- `key_profile_mismatch` (HTTP status 400)

  After this request, the External Key and the Workspace would not have the same user profile. A key and its Workspace must have the same user profile, or both have none.

- `organization_not_eligible` (HTTP status 400)

  The feature isn't offered to this organization. The error's `message` names the kind of organization or, when it names none, says to contact your Anthropic account team.

- `region_not_supported` (HTTP status 400)

  The request names a region code that the control does not take from this organization. The message names the field.

- `storage_not_approved` (HTTP status 400)

  Anthropic has not approved keeping data in a customer-owned storage bucket for the organization, project or user profile this request applies to, or has paused or withdrawn its approval. If you did not expect this, contact Anthropic.

- `sandbox_egress_restricted` (HTTP status 403)

  The request came from a Claude sandbox with restricted network access, which is not allowed to make this request. Send it from outside the sandbox, or from a sandbox with unrestricted network access.

- `gcp_project_controlled_by_another_organization` (HTTP status 409)

  Another organization has data controls turned on for this Google Cloud project, or turned them off recently. The message says how long to wait.

- `storage_in_use` (HTTP status 409)

  The bucket is already in use, or was in use recently. Name a different bucket.

- `authorization_check_unavailable` (HTTP status 503)

  One of the organization's approvals from Anthropic could not be read right now, so nothing was done. Retry, after the `Retry-After` delay if the response gives one.

#### Example

```bash
curl https://api.anthropic.com/v1/organizations/providers/google/projects/$PROJECT_NUMBER/data_controls \
    -H 'Content-Type: application/json' \
    -H 'anthropic-version: 2026-10-21' \
    -H 'anthropic-beta: google-managed-data-controls-2026-09-01' \
    -H "Authorization: Bearer $ANTHROPIC_API_KEY" \
    -d '{}'
```

##### Response (200)

```json
{
  "cmek": {
    "retired_keys": [
      {
        "expires_at": "2019-12-27T18:11:19.117Z",
        "external_key_id": "ekey_01SDCCSbTxrXDpWc1phhtcfK",
        "region": "us"
      }
    ],
    "type": "disabled"
  },
  "project_number": "123456789012",
  "storage": {
    "retired_buckets": [
      {
        "bucket_name": "bucket_name",
        "expires_at": "2019-12-27T18:11:19.117Z",
        "project_number": "project_number",
        "region": "us"
      }
    ],
    "type": "disabled"
  },
  "type": "google_managed_project_data_controls",
  "updated_at": "2019-12-27T18:11:19.117Z"
}
```

## Organization › Users

### List Users

**GET** `/v1/organizations/users`

List the organization's members.

#### Query parameters

- `after_id: optional string`

  ID of the object to use as a cursor for pagination. When provided, returns the page of results immediately after this object.

- `before_id: optional string`

  ID of the object to use as a cursor for pagination. When provided, returns the page of results immediately before this object.

- `email: optional string`

  Filter by user email.

  format: email

- `limit: optional number`

  Number of items to return per page.

  Defaults to `20`. Ranges from `1` to `1000`.

  default: 20, minimum: 1, maximum: 1000

- `"roles[]": optional array of string`

  Filter to items whose `role` equals one of the supplied values. Repeatable; values are OR'ed together.

  Accepted values depend on the organization type: Console and API organizations accept `user`, `developer`, `billing`, `admin`, and `claude_code_user`; Claude Enterprise organizations accept `user`, `owner`, `primary_owner`, `membership_admin`, and `managed`.

#### Headers

- `"anthropic-version": optional string`

  The version of the Claude API you want to use.

  Read more about versioning and our version history [here](https://platform.claude.com/docs/en/api/versioning?sdk=http).

#### Returns

- `data: array of BetaOrganizationUser`

  - `type: "user"`

    Object type.

    For Users, this is always `"user"`.

    default: user

  - `id: string`

    ID of the User.

  - `added_at: string`

    RFC 3339 datetime string indicating when the User joined the Organization.

    format: date-time

  - `email: string`

    Email of the User.

  - `name: string`

    Name of the User.

  - `role: BetaOrganizationRole`

    Organization role of the User.

    - `"admin"`

    - `"billing"`

    - `"claude_code_user"`

    - `"developer"`

    - `"managed"`

    - `"membership_admin"`

    - `"owner"`

    - `"primary_owner"`

    - `"user"`

- `first_id: string or null`

  First ID in the `data` list. Can be used as the `before_id` for the previous page.

- `has_more: boolean`

  Indicates if there are more results in the requested page direction.

- `last_id: string or null`

  Last ID in the `data` list. Can be used as the `after_id` for the next page.

#### Example

```bash
curl https://api.anthropic.com/v1/organizations/users \
    -H 'anthropic-version: 2026-10-21' \
    -H "Authorization: Bearer $ANTHROPIC_API_KEY"
```

##### Response (200)

```json
{
  "data": [
    {
      "id": "user_01WxYzAbCdEfGhJkMnPqRsTu",
      "added_at": "2024-10-30T23:58:27.427722Z",
      "email": "user@example.com",
      "name": "Jane Doe",
      "role": "admin",
      "type": "user"
    }
  ],
  "first_id": "first_id",
  "has_more": true,
  "last_id": "last_id"
}
```

### Get User

**GET** `/v1/organizations/users/{user_id}`

Retrieve a member of the organization by user ID.

#### Path parameters

- `user_id: string`

  ID of the User.

#### Headers

- `"anthropic-version": optional string`

  The version of the Claude API you want to use.

  Read more about versioning and our version history [here](https://platform.claude.com/docs/en/api/versioning?sdk=http).

#### Returns

- `BetaOrganizationUser object`

  - `type: "user"`

    Object type.

    For Users, this is always `"user"`.

    default: user

  - `id: string`

    ID of the User.

  - `added_at: string`

    RFC 3339 datetime string indicating when the User joined the Organization.

    format: date-time

  - `email: string`

    Email of the User.

  - `name: string`

    Name of the User.

  - `role: BetaOrganizationRole`

    Organization role of the User.

    - `"admin"`

    - `"billing"`

    - `"claude_code_user"`

    - `"developer"`

    - `"managed"`

    - `"membership_admin"`

    - `"owner"`

    - `"primary_owner"`

    - `"user"`

#### Example

```bash
curl https://api.anthropic.com/v1/organizations/users/$USER_ID \
    -H 'anthropic-version: 2026-10-21' \
    -H "Authorization: Bearer $ANTHROPIC_API_KEY"
```

##### Response (200)

```json
{
  "id": "user_01WxYzAbCdEfGhJkMnPqRsTu",
  "added_at": "2024-10-30T23:58:27.427722Z",
  "email": "user@example.com",
  "name": "Jane Doe",
  "role": "admin",
  "type": "user"
}
```

### Update User

**POST** `/v1/organizations/users/{user_id}`

Update a member's organization role.

#### Path parameters

- `user_id: string`

  ID of the User.

#### Headers

- `"anthropic-version": optional string`

  The version of the Claude API you want to use.

  Read more about versioning and our version history [here](https://platform.claude.com/docs/en/api/versioning?sdk=http).

#### Body parameters

- `role: "billing" or "claude_code_user" or "developer" or 2 more`

  New role for the User.

  The accepted values depend on the organization type. Console and API organizations accept `user`, `developer`, `billing`, and `claude_code_user`; `admin` cannot be assigned through the API. Claude Enterprise organizations accept `user` and `managed`; changing a User's role to `managed` requires the `write:rbac_groups` scope in addition to `write:members`.

  - `"billing"`

  - `"claude_code_user"`

  - `"developer"`

  - `"managed"`

  - `"user"`

#### Returns

- `BetaOrganizationUser object`

  - `type: "user"`

    Object type.

    For Users, this is always `"user"`.

    default: user

  - `id: string`

    ID of the User.

  - `added_at: string`

    RFC 3339 datetime string indicating when the User joined the Organization.

    format: date-time

  - `email: string`

    Email of the User.

  - `name: string`

    Name of the User.

  - `role: BetaOrganizationRole`

    Organization role of the User.

    - `"admin"`

    - `"billing"`

    - `"claude_code_user"`

    - `"developer"`

    - `"managed"`

    - `"membership_admin"`

    - `"owner"`

    - `"primary_owner"`

    - `"user"`

#### Errors

Any method can also return the general [HTTP errors](https://platform.claude.com/docs/en/api/errors?sdk=http).

Each code below is the value of `error.details.error_code` in the response body.

- `sandbox_egress_restricted` (HTTP status 403)

  The request came from a Claude sandbox with restricted network access, which is not allowed to make this request. Send it from outside the sandbox, or from a sandbox with unrestricted network access.

#### Example

```bash
curl https://api.anthropic.com/v1/organizations/users/$USER_ID \
    -H 'Content-Type: application/json' \
    -H 'anthropic-version: 2026-10-21' \
    -H "Authorization: Bearer $ANTHROPIC_API_KEY" \
    -d '{
          "role": "user"
        }'
```

##### Response (200)

```json
{
  "id": "user_01WxYzAbCdEfGhJkMnPqRsTu",
  "added_at": "2024-10-30T23:58:27.427722Z",
  "email": "user@example.com",
  "name": "Jane Doe",
  "role": "admin",
  "type": "user"
}
```

### Remove User

**DELETE** `/v1/organizations/users/{user_id}`

Remove a member from the organization.

#### Path parameters

- `user_id: string`

  ID of the User.

#### Headers

- `"anthropic-version": optional string`

  The version of the Claude API you want to use.

  Read more about versioning and our version history [here](https://platform.claude.com/docs/en/api/versioning?sdk=http).

#### Returns

- `type: "user_deleted"`

  Deleted object type.

  For Users, this is always `"user_deleted"`.

  default: user_deleted

- `user_id: string`

  ID of the User.

- `id: string`

  **Deprecated**: Use `user_id` instead; `id` always has the same value.

  ID of the User.

#### Errors

Any method can also return the general [HTTP errors](https://platform.claude.com/docs/en/api/errors?sdk=http).

Each code below is the value of `error.details.error_code` in the response body.

- `cannot_remove_last_member` (HTTP status 400)

  The user is the organization's only member. Add another member before removing this one.

- `api_key_requester_unconfirmed` (HTTP status 403)

  The API could not confirm that this request came from your organization, so it refused a change to an API key. If you were updating an API key, the key did not change. If you were archiving a service account, it is archived, but some of its API keys are not. If you were removing a user, they are still a member, but they may be signed out and some of their API keys may be turned off. It is safe to send the same request again. If the error continues, contact Anthropic support and give them the `request_id` from this response.

- `sandbox_egress_restricted` (HTTP status 403)

  The request came from a Claude sandbox with restricted network access, which is not allowed to make this request. Send it from outside the sandbox, or from a sandbox with unrestricted network access.

- `concurrent_membership_change` (HTTP status 409)

  Another change to the organization's members is in progress. Retry the request once it completes.

#### Example

```bash
curl https://api.anthropic.com/v1/organizations/users/$USER_ID \
    -X DELETE \
    -H 'anthropic-version: 2026-10-21' \
    -H "Authorization: Bearer $ANTHROPIC_API_KEY"
```

##### Response (200)

```json
{
  "id": "user_01WxYzAbCdEfGhJkMnPqRsTu",
  "type": "user_deleted",
  "user_id": "user_01WxYzAbCdEfGhJkMnPqRsTu"
}
```

### Sign Out User

**POST** `/v1/organizations/users/{user_id}/sign_out`

Sign a member out of Claude everywhere, without removing them from the organization. This ends their sign-in sessions and removes their trusted devices wherever they use Claude, including other organizations and individual plans. It also ends the OAuth tokens issued to them for this organization, so apps such as Claude Code must sign in again.

A token can take up to an hour to stop working, though it almost always stops at once. The member keeps their role and can sign in again right away. To keep them out, remove them from the organization or, if your organization uses single sign-on, block them in your identity provider. Signing out does not end API keys, OAuth tokens that were not issued for this organization, or the member's Claude Code cloud sessions and routines.

You cannot sign out the organization's primary owner or the person your API key or token acts for, and a request to sign out another owner, a member with owner permissions, or a membership admin may be refused. A refused request returns a `400` or `403` error that says why. If the request returns `503`, send it again to finish; anything already ended stays ended.

Every request must include the beta header `anthropic-beta: admin-user-sign-out-2026-10-08`. A request without it returns `400`. Sign-out is in beta for Claude Enterprise organizations. In an organization where it is not enabled, a request returns `400` with `error_code` `organization_not_enrolled_in_beta`. In a Claude Enterprise organization, an API key needs the `write:members` scope; a key without it gets `403`.

#### Path parameters

- `user_id: string`

  ID of the User.

#### Headers

- `"anthropic-version": optional string`

  The version of the Claude API you want to use.

  Read more about versioning and our version history [here](https://platform.claude.com/docs/en/api/versioning?sdk=http).

- `"anthropic-beta": array of AnthropicBeta`

  This endpoint is in beta: requests must send `admin-user-sign-out-2026-10-08` in this header.

  - `string`

  - `"computer-use-2024-10-22"`

  - `"computer-use-2025-01-24"`

  - `"output-128k-2025-02-19"`

  - `"mcp-client-2025-04-04"`

  - `"mcp-client-2025-11-20"`

  - `"dev-full-thinking-2025-05-14"`

  - `"interleaved-thinking-2025-05-14"`

  - `"code-execution-2025-05-22"`

  - `"context-1m-2025-08-07"`

  - `"context-management-2025-06-27"`

  - `"model-context-window-exceeded-2025-08-26"`

  - `"fast-mode-2026-02-01"`

  - `"output-300k-2026-03-24"`

  - `"user-profiles-2026-03-24"`

  - `"user-profiles-2026-08-18"`

  - `"user-profiles-2026-09-04"`

  - `"advisor-tool-2026-03-01"`

  - `"managed-agents-2026-04-01"`

  - `"dreaming-2026-04-21"`

  - `"thinking-token-count-2026-05-13"`

  - `"server-side-fallback-2026-06-01"`

  - `"server-side-fallback-2026-07-01"`

  - `"fallback-credit-2026-06-01"`

  - `"fallback-credit-2026-07-01"`

  - `"agent-memory-2026-07-22"`

  - `"mid-conversation-tool-changes-2026-07-01"`

  - `"compact-2026-01-12"`

  - `"computer-use-2025-11-24"`

  - `"mcp-tunnels-2026-06-22"`

  - `"structured-outputs-2025-11-13"`

  - `"task-budgets-2026-03-13"`

  - `"thinking-display-updates-2026-08-18"`

  - `"mid-conversation-output-config-2026-07-01"`

  - `"thinking-binding-controls-2026-08-01"`

  - `"mid-conversation-system-clear-at-2026-08-21"`

  - `"compact-2026-09-04"`

  - `"inline-tools-2026-09-15"`

  - `"mcp-client-2026-09-15"`

  - `"ce-plugins-2026-09-01"`

  - `"spend-limit-reads-2026-09-26"`

  - `"telemetry-destinations-2026-08-11"`

  - `"webhooks-2026-10-07"`

  - `"admin-user-sign-out-2026-10-08"`

  - `"message-threads-2026-08-12"`

  - `"analytics-usage-cost-2026-08-24"`

  - `"experimental-claude-tag-2026-10-21"`

  - `"admin-ip-allowlist-2026-10-22"`

  - `"ce-claude-code-managed-settings-2026-10-06"`

  - `"ce-connectors-2026-09-16"`

  - `"ce-project-tags-2026-10-09"`

  - `"efs-2026-10-01"`

  - `"google-managed-data-controls-2026-09-01"`

  - `"mcp-client-2026-11-21"`

  - `"platform-efs-attestation-2026-11-05"`

  - `"resumption-2026-10-08"`

  - `"thinking-display-titles-2026-12-01"`

  - `"user-profiles-billing-2026-10-01"`

#### Returns

- `BetaOrganizationUser object`

  - `type: "user"`

    Object type.

    For Users, this is always `"user"`.

    default: user

  - `id: string`

    ID of the User.

  - `added_at: string`

    RFC 3339 datetime string indicating when the User joined the Organization.

    format: date-time

  - `email: string`

    Email of the User.

  - `name: string`

    Name of the User.

  - `role: BetaOrganizationRole`

    Organization role of the User.

    - `"admin"`

    - `"billing"`

    - `"claude_code_user"`

    - `"developer"`

    - `"managed"`

    - `"membership_admin"`

    - `"owner"`

    - `"primary_owner"`

    - `"user"`

#### Errors

Any method can also return the general [HTTP errors](https://platform.claude.com/docs/en/api/errors?sdk=http).

Each code below is the value of `error.details.error_code` in the response body.

- `cannot_sign_out_primary_owner` (HTTP status 400)

  The member is the organization's primary owner, whom no API key or token can sign out.

- `cannot_sign_out_self` (HTTP status 400)

  The member is the user the API key or token belongs to.

- `organization_not_enrolled_in_beta` (HTTP status 400)

  The beta that the endpoint requires is not enabled for the organization. The message names the beta value.

- `cannot_sign_out_managed_member` (HTTP status 403)

  The member has the `managed` role, and this API key or token cannot sign them out. The error message says which keys and tokens can.

- `cannot_sign_out_membership_admin` (HTTP status 403)

  The member is a membership admin, and the person the API key or token belongs to is not allowed to sign out membership admins.

- `cannot_sign_out_owner` (HTTP status 403)

  The member is an owner or has owner permissions, and this API key or token cannot sign them out. In a Claude Enterprise organization, an API key with the `write:members` scope can.

- `cannot_sign_out_privileged_member` (HTTP status 403)

  This OAuth token cannot sign out a membership admin or a member whose roles grant owner, user management, or identity and access management.

- `sandbox_egress_restricted` (HTTP status 403)

  The request came from a Claude sandbox with restricted network access, which is not allowed to make this request. Send it from outside the sandbox, or from a sandbox with unrestricted network access.

#### Example

```bash
curl https://api.anthropic.com/v1/organizations/users/$USER_ID/sign_out \
    -X POST \
    -H 'Content-Length: 0' \
    -H 'anthropic-version: 2026-10-21' \
    -H 'anthropic-beta: admin-user-sign-out-2026-10-08' \
    -H "Authorization: Bearer $ANTHROPIC_API_KEY"
```

##### Response (200)

```json
{
  "id": "user_01WxYzAbCdEfGhJkMnPqRsTu",
  "added_at": "2024-10-30T23:58:27.427722Z",
  "email": "user@example.com",
  "name": "Jane Doe",
  "role": "admin",
  "type": "user"
}
```

## Organization › Workspaces

### List Workspaces

**GET** `/v1/organizations/workspaces`

List Workspaces

#### Query parameters

- `after_id: optional string`

  ID of the object to use as a cursor for pagination. When provided, returns the page of results immediately after this object.

- `before_id: optional string`

  ID of the object to use as a cursor for pagination. When provided, returns the page of results immediately before this object.

- `"ids[]": optional array of string`

  Only the Workspaces with these IDs, at most 100. `include_archived` and `include_default` still apply, and IDs of Workspaces the caller can't list are left out.

- `include_archived: optional boolean`

  Whether to include Workspaces that have been archived in the response

  default: false

- `include_default: optional boolean`

  Whether to include the organization's default Workspace in the response

  default: false

- `limit: optional number`

  Number of items to return per page.

  Defaults to `20`. Ranges from `1` to `1000`.

  default: 20, minimum: 1, maximum: 1000

- `"user_profile_ids[]": optional array of string`

  Only the Workspaces with one of these user profiles (`uprof_...`) attached. At most 10 IDs. `before_id` isn't accepted with this filter; page forward with `after_id`.

  maxItems: 10

#### Headers

- `"anthropic-version": optional string`

  The version of the Claude API you want to use.

  Read more about versioning and our version history [here](https://platform.claude.com/docs/en/api/versioning?sdk=http).

- `"anthropic-beta": optional array of AnthropicBeta`

  Optional. Send `efs-2026-10-01` in this header to use this endpoint's beta features: additional parameters, accepted values and response fields.

  - `string`

  - `"computer-use-2024-10-22"`

  - `"computer-use-2025-01-24"`

  - `"output-128k-2025-02-19"`

  - `"mcp-client-2025-04-04"`

  - `"mcp-client-2025-11-20"`

  - `"dev-full-thinking-2025-05-14"`

  - `"interleaved-thinking-2025-05-14"`

  - `"code-execution-2025-05-22"`

  - `"context-1m-2025-08-07"`

  - `"context-management-2025-06-27"`

  - `"model-context-window-exceeded-2025-08-26"`

  - `"fast-mode-2026-02-01"`

  - `"output-300k-2026-03-24"`

  - `"user-profiles-2026-03-24"`

  - `"user-profiles-2026-08-18"`

  - `"user-profiles-2026-09-04"`

  - `"advisor-tool-2026-03-01"`

  - `"managed-agents-2026-04-01"`

  - `"dreaming-2026-04-21"`

  - `"thinking-token-count-2026-05-13"`

  - `"server-side-fallback-2026-06-01"`

  - `"server-side-fallback-2026-07-01"`

  - `"fallback-credit-2026-06-01"`

  - `"fallback-credit-2026-07-01"`

  - `"agent-memory-2026-07-22"`

  - `"mid-conversation-tool-changes-2026-07-01"`

  - `"compact-2026-01-12"`

  - `"computer-use-2025-11-24"`

  - `"mcp-tunnels-2026-06-22"`

  - `"structured-outputs-2025-11-13"`

  - `"task-budgets-2026-03-13"`

  - `"thinking-display-updates-2026-08-18"`

  - `"mid-conversation-output-config-2026-07-01"`

  - `"thinking-binding-controls-2026-08-01"`

  - `"mid-conversation-system-clear-at-2026-08-21"`

  - `"compact-2026-09-04"`

  - `"inline-tools-2026-09-15"`

  - `"mcp-client-2026-09-15"`

  - `"ce-plugins-2026-09-01"`

  - `"spend-limit-reads-2026-09-26"`

  - `"telemetry-destinations-2026-08-11"`

  - `"webhooks-2026-10-07"`

  - `"admin-user-sign-out-2026-10-08"`

  - `"message-threads-2026-08-12"`

  - `"analytics-usage-cost-2026-08-24"`

  - `"experimental-claude-tag-2026-10-21"`

  - `"admin-ip-allowlist-2026-10-22"`

  - `"ce-claude-code-managed-settings-2026-10-06"`

  - `"ce-connectors-2026-09-16"`

  - `"ce-project-tags-2026-10-09"`

  - `"efs-2026-10-01"`

  - `"google-managed-data-controls-2026-09-01"`

  - `"mcp-client-2026-11-21"`

  - `"platform-efs-attestation-2026-11-05"`

  - `"resumption-2026-10-08"`

  - `"thinking-display-titles-2026-12-01"`

  - `"user-profiles-billing-2026-10-01"`

#### Returns

- `data: array of BetaWorkspace`

  - `type: "workspace"`

    Object type.

    For Workspaces, this is always `"workspace"`.

    default: workspace

  - `id: string`

    ID of the Workspace.

  - `archived_at: string or null`

    RFC 3339 datetime string indicating when the Workspace was archived, or `null` if the Workspace is not archived.

    format: date-time

  - `compartment_id: string`

    Identifier for this Workspace's encryption compartment. When you configure an
    AWS KMS customer-managed encryption key (CMEK) that isn't bound to a user
    profile, reference this value in your KMS key-policy condition so the key is
    scoped to this compartment. On GCP and Azure, Anthropic enforces the compartment
    binding automatically; you do not need to reference this value in your key
    configuration. See the CMEK integration guide for the required key
    configuration; unless your organization is on Claude Platform on AWS, it
    includes a separate value used during key validation. On Claude Platform on AWS
    there is no separate validation value: your organization's own key is validated
    against this Workspace's own value when it is attached, so if its key policy
    uses the compartment condition, add this value to it before attaching the key.

  - `created_at: string`

    RFC 3339 datetime string indicating when the Workspace was created.

    format: date-time

  - `data_residency: BetaDataResidency`

    Data residency configuration.

    - `allowed_inference_geos: array of BetaAllowedInferenceGeo or "unrestricted"`

      Permitted inference geo values. 'unrestricted' means all geos are allowed.

      - `Geos = array of BetaAllowedInferenceGeo`

        - `"global"`

        - `"us"`

      - `"unrestricted"`

    - `default_inference_geo: "global" or "us"`

      Default inference geo applied when requests omit the parameter.

      - `"global"`

      - `"us"`

    - `workspace_geo: "us"`

      Geographic region for workspace data storage. Immutable after creation.

  - `display_color: string`

    Hex color code representing the Workspace in the Anthropic Console.

  - `external_key_id: string or null`

    ID of the customer-managed encryption key (CMEK) configuration to use for this
    Workspace. Setting this field requires CMEK to be enabled for your
    organization. When set, data stored for this Workspace is encrypted with the
    referenced key. Create key configurations with the External Keys API. On
    Claude Platform on AWS the value for an AWS KMS key is the key's ARN, and your
    organization's own key must be a single-Region key in the same Region as the
    Workspace. If that key is outside the Workspace's AWS account, it can be attached
    only by updating an active Workspace. On that platform the key is validated
    against this Workspace when it is attached, so a key-policy problem is reported
    as an error on this request. This field is write-once: once a key is attached to
    a Workspace it cannot be detached or replaced. To rotate key material, rotate
    the underlying key on your cloud KMS; the `external_key_id` stays the same.

  - `name: string`

    Name of the Workspace.

  - `tags: map[string]`

    User-defined tags as string key-value pairs. Keys may not begin with `anthropic`.

  - `user_profile_id: string or null`

    ID of the user profile attached to the Workspace, or null if it has none. Every inference request through a Workspace that has a user profile must name that profile.

  - `inference_data_privacy: optional BetaInferenceDataPrivacy`

    Where the Workspace's retained inference data and transcript copies go, and whether Anthropic's human review applies. The API returns this object only if you send `efs-2026-10-01` in the `anthropic-beta` header. The object includes `safeguards_storage` even if your organization doesn't have External Storage enabled. Each of the object's other fields appears only if the corresponding feature is enabled.

    - `human_review: optional BetaAnthropicHumanReview`

      The Workspace's human review setting. Human review is off only while this is `disabled` and Anthropic's approval stands.

      - `type: "disabled" or "enabled"`

        - `"disabled"`

        - `"enabled"`

    - `safeguards_storage: optional BetaStorageMember`

      Where the data Anthropic's safeguards systems retain for the Workspace goes. `external` sends it to the External Storage that `external_storage_id` names. `internal` means no External Storage: it goes to Anthropic's storage or, on a cloud provider's platform, to that provider's storage. `none` means that the organization's zero data retention applies, even if External Storage is still attached. A recent change may not have taken effect yet.

      - `BetaInternalStorage object`

        No External Storage for this purpose.

        - `type: "internal"`

          default: internal

      - `BetaExternalStorageMember object`

        The organization's External Storage that `external_storage_id` names.

        - `type: "external"`

          default: external

        - `external_storage_id: string`

          The External Storage ID, which starts with `estrg_`. Through Claude Platform on AWS, storage whose `provider_config.type` is `aws` has its bucket ARN as its ID instead: `arn:<partition>:s3:::<bucket_name>`, where `<partition>` is the partition of the bucket's region.

      - `BetaNoStorage object`

        The organization's zero data retention applies. For `safeguards_storage` only.

        - `type: "none"`

          default: none

    - `transcripts_storage: optional BetaStorageMember`

      Where copies of the Workspace's transcripts and its cases (Anthropic's safety findings about those transcripts) go. `external` sends them to the External Storage that `external_storage_id` names. `internal` means no External Storage, so no copies are made. A recent change may not have taken effect yet.

- `first_id: string or null`

  First ID in the `data` list. Can be used as the `before_id` for the previous page.

- `has_more: boolean`

  Indicates if there are more results in the requested page direction.

- `last_id: string or null`

  Last ID in the `data` list. Can be used as the `after_id` for the next page.

#### Example

```bash
curl https://api.anthropic.com/v1/organizations/workspaces \
    -H 'anthropic-version: 2026-10-21' \
    -H "Authorization: Bearer $ANTHROPIC_API_KEY"
```

##### Response (200)

```json
{
  "data": [
    {
      "id": "wrkspc_01AbCdEfGhJkLmNpQrStUvWx",
      "archived_at": "2024-11-01T23:59:27.427722Z",
      "compartment_id": "f8a7b6c5-4d3e-4f1a-8b9c-0d1e2f3a4b5c",
      "created_at": "2024-10-30T23:58:27.427722Z",
      "data_residency": {
        "allowed_inference_geos": "unrestricted",
        "default_inference_geo": "global",
        "workspace_geo": "us"
      },
      "display_color": "#6C5BB9",
      "external_key_id": "ekey_01SDCCSbTxrXDpWc1phhtcfK",
      "name": "Workspace Name",
      "tags": {
        "env": "prod",
        "team": "platform"
      },
      "type": "workspace",
      "user_profile_id": "uprof_01SDCCSbTxrXDpWc1phhtcfK",
      "inference_data_privacy": {
        "human_review": {
          "type": "disabled"
        },
        "safeguards_storage": {
          "type": "internal"
        },
        "transcripts_storage": {
          "type": "internal"
        }
      }
    }
  ],
  "first_id": "first_id",
  "has_more": true,
  "last_id": "last_id"
}
```

#### Example (Claude Platform on AWS)

```bash
curl https://aws-external-anthropic.$AWS_REGION.api.aws/v1/organizations/workspaces \
    -H 'anthropic-version: 2026-10-21' \
    --aws-sigv4 "aws:amz:$AWS_REGION:aws-external-anthropic" \
    --user "$AWS_ACCESS_KEY_ID:$AWS_SECRET_ACCESS_KEY" \
    -H "x-amz-security-token: $AWS_SESSION_TOKEN" \
    -H "anthropic-workspace-id: $ANTHROPIC_AWS_WORKSPACE_ID"
```

#### Example (Google Cloud, Anthropic managed)

```bash
curl https://claude.googleapis.com/v1/projects/$ANTHROPIC_GOOGLE_CLOUD_PROJECT/locations/global/claudeOrganization/invoke/v1/organizations/workspaces \
    -H 'anthropic-version: 2026-10-21' \
    -H "Authorization: Bearer $(gcloud auth application-default print-access-token)"
```

### Create Workspace

**POST** `/v1/organizations/workspaces`

Create Workspace

#### Headers

- `"anthropic-version": optional string`

  The version of the Claude API you want to use.

  Read more about versioning and our version history [here](https://platform.claude.com/docs/en/api/versioning?sdk=http).

- `"anthropic-beta": optional array of AnthropicBeta`

  Optional header to specify the beta version(s) you want to use.

  - `string`

  - `"computer-use-2024-10-22"`

  - `"computer-use-2025-01-24"`

  - `"output-128k-2025-02-19"`

  - `"mcp-client-2025-04-04"`

  - `"mcp-client-2025-11-20"`

  - `"dev-full-thinking-2025-05-14"`

  - `"interleaved-thinking-2025-05-14"`

  - `"code-execution-2025-05-22"`

  - `"context-1m-2025-08-07"`

  - `"context-management-2025-06-27"`

  - `"model-context-window-exceeded-2025-08-26"`

  - `"fast-mode-2026-02-01"`

  - `"output-300k-2026-03-24"`

  - `"user-profiles-2026-03-24"`

  - `"user-profiles-2026-08-18"`

  - `"user-profiles-2026-09-04"`

  - `"advisor-tool-2026-03-01"`

  - `"managed-agents-2026-04-01"`

  - `"dreaming-2026-04-21"`

  - `"thinking-token-count-2026-05-13"`

  - `"server-side-fallback-2026-06-01"`

  - `"server-side-fallback-2026-07-01"`

  - `"fallback-credit-2026-06-01"`

  - `"fallback-credit-2026-07-01"`

  - `"agent-memory-2026-07-22"`

  - `"mid-conversation-tool-changes-2026-07-01"`

  - `"compact-2026-01-12"`

  - `"computer-use-2025-11-24"`

  - `"mcp-tunnels-2026-06-22"`

  - `"structured-outputs-2025-11-13"`

  - `"task-budgets-2026-03-13"`

  - `"thinking-display-updates-2026-08-18"`

  - `"mid-conversation-output-config-2026-07-01"`

  - `"thinking-binding-controls-2026-08-01"`

  - `"mid-conversation-system-clear-at-2026-08-21"`

  - `"compact-2026-09-04"`

  - `"inline-tools-2026-09-15"`

  - `"mcp-client-2026-09-15"`

  - `"ce-plugins-2026-09-01"`

  - `"spend-limit-reads-2026-09-26"`

  - `"telemetry-destinations-2026-08-11"`

  - `"webhooks-2026-10-07"`

  - `"admin-user-sign-out-2026-10-08"`

  - `"message-threads-2026-08-12"`

  - `"analytics-usage-cost-2026-08-24"`

  - `"experimental-claude-tag-2026-10-21"`

  - `"admin-ip-allowlist-2026-10-22"`

  - `"ce-claude-code-managed-settings-2026-10-06"`

  - `"ce-connectors-2026-09-16"`

  - `"ce-project-tags-2026-10-09"`

  - `"efs-2026-10-01"`

  - `"google-managed-data-controls-2026-09-01"`

  - `"mcp-client-2026-11-21"`

  - `"platform-efs-attestation-2026-11-05"`

  - `"resumption-2026-10-08"`

  - `"thinking-display-titles-2026-12-01"`

  - `"user-profiles-billing-2026-10-01"`

#### Body parameters

- `name: string`

  Name of the Workspace.

  minLength: 1, maxLength: 255

- `data_residency: optional BetaDataResidencyCreateConfig or null`

  Data residency configuration for the workspace. If omitted, defaults to `workspace_geo: "us"`, `allowed_inference_geos: "unrestricted"`, and `default_inference_geo: "global"`.

  - `allowed_inference_geos: optional array of BetaAllowedInferenceGeo or "unrestricted" or null`

    Permitted inference geo values. Defaults to 'unrestricted' if omitted, which allows all geos. Use the string 'unrestricted' to allow all geos, or a list of specific geos.

    - `Geos = array of BetaAllowedInferenceGeo`

      - `"global"`

      - `"us"`

    - `"unrestricted"`

  - `default_inference_geo: optional "global" or "us" or null`

    Default inference geo applied when requests omit the parameter. Defaults to 'global' if omitted. Must be a member of `allowed_inference_geos` unless `allowed_inference_geos` is `"unrestricted"`.

    - `"global"`

    - `"us"`

  - `workspace_geo: optional "us" or null`

    Geographic region for workspace data storage. Immutable after creation. Defaults to 'us' if omitted.

- `display_color: optional string or null`

  Hex color code representing the Workspace in the Anthropic Console.

  maxLength: 7, pattern: ^#[0-9A-Fa-f]{6}$

- `external_key_id: optional string or null`

  ID of the customer-managed encryption key (CMEK) configuration to use for this
  Workspace. Setting this field requires CMEK to be enabled for your
  organization. When set, data stored for this Workspace is encrypted with the
  referenced key. Create key configurations with the External Keys API. On
  Claude Platform on AWS the value for an AWS KMS key is the key's ARN, and your
  organization's own key must be a single-Region key in the same Region as the
  Workspace. If that key is outside the Workspace's AWS account, it can be attached
  only by updating an active Workspace. On that platform the key is validated
  against this Workspace when it is attached, so a key-policy problem is reported
  as an error on this request. This field is write-once: once a key is attached to
  a Workspace it cannot be detached or replaced. To rotate key material, rotate
  the underlying key on your cloud KMS; the `external_key_id` stays the same.

- `inference_data_privacy: optional BetaInferenceDataPrivacyCreateParam`

  Where the Workspace's retained inference data and transcript copies go, and whether Anthropic's human review applies. Requires `efs-2026-10-01` in the `anthropic-beta` header. The field can't be null. If you omit it, `human_review` defaults to `enabled`, and both `safeguards_storage` and `transcripts_storage` default to `internal`. With zero data retention, `safeguards_storage` defaults to `none` instead. To set this field, use an OAuth token or an API key that belongs to a user or a service account. An Admin API key can only set `safeguards_storage` to `none`, and only if the organization is on zero data retention and the change doesn't detach storage.

  - `human_review: optional BetaAnthropicHumanReviewParam`

    Whether Anthropic's human review applies to the Workspace. `disabled` needs Anthropic's approval. When omitted, `enabled`. Cannot be null.

    - `type: "disabled" or "enabled"`

      - `"disabled"`

      - `"enabled"`

  - `safeguards_storage: optional BetaStorageMemberParam`

    Where the data Anthropic's safeguards systems retain for the Workspace goes. `external` sends it, once the attach takes effect, to the External Storage that `external_storage_id` names. `internal` means no External Storage: it goes to Anthropic's storage or, on a cloud provider's platform, to that provider's storage. Organizations with zero data retention must use the Console to change to `internal`. For these organizations, `none` turns retention off and detaches this field's External Storage, while changing to `external` turns retention on. If an existing Workspace can't change to `external`, create a new one with that storage. When omitted, `internal`, or `none` with zero data retention. Cannot be null.

    - `BetaInternalStorageParam object`

      No External Storage for this purpose.

      - `type: "internal"`

    - `BetaExternalStorageMemberParam object`

      The organization's External Storage that `external_storage_id` names.

      - `type: "external"`

      - `external_storage_id: string`

        The External Storage ID, which starts with `estrg_`. Through Claude Platform on AWS, storage whose `provider_config.type` is `aws` has its bucket ARN as its ID instead: `arn:<partition>:s3:::<bucket_name>`, where `<partition>` is the partition of the bucket's region.

    - `BetaNoStorageParam object`

      The organization's zero data retention applies. For `safeguards_storage` only.

      - `type: "none"`

  - `transcripts_storage: optional BetaStorageMemberParam`

    Where copies of the Workspace's transcripts and its cases (Anthropic's safety findings about those transcripts) go. `external` sends them, once the attach takes effect, to the External Storage that `external_storage_id` names. `internal` means no External Storage, so no copies are made. When omitted, `internal`. Cannot be null.

- `tags: optional map[string] or null`

  User-defined tags as string key-value pairs. Keys may not begin with `anthropic`.

- `user_profile_id: optional string or null`

  ID of a user profile to attach to the Workspace. Every inference request through the Workspace must then name this user profile; the API rejects a request that names none or a different one. The user profile can't be replaced or removed later, and it can't be deleted until every Workspace that has it is archived.

#### Returns

- `BetaWorkspace object`

  - `type: "workspace"`

    Object type.

    For Workspaces, this is always `"workspace"`.

    default: workspace

  - `id: string`

    ID of the Workspace.

  - `archived_at: string or null`

    RFC 3339 datetime string indicating when the Workspace was archived, or `null` if the Workspace is not archived.

    format: date-time

  - `compartment_id: string`

    Identifier for this Workspace's encryption compartment. When you configure an
    AWS KMS customer-managed encryption key (CMEK) that isn't bound to a user
    profile, reference this value in your KMS key-policy condition so the key is
    scoped to this compartment. On GCP and Azure, Anthropic enforces the compartment
    binding automatically; you do not need to reference this value in your key
    configuration. See the CMEK integration guide for the required key
    configuration; unless your organization is on Claude Platform on AWS, it
    includes a separate value used during key validation. On Claude Platform on AWS
    there is no separate validation value: your organization's own key is validated
    against this Workspace's own value when it is attached, so if its key policy
    uses the compartment condition, add this value to it before attaching the key.

  - `created_at: string`

    RFC 3339 datetime string indicating when the Workspace was created.

    format: date-time

  - `data_residency: BetaDataResidency`

    Data residency configuration.

    - `allowed_inference_geos: array of BetaAllowedInferenceGeo or "unrestricted"`

      Permitted inference geo values. 'unrestricted' means all geos are allowed.

      - `Geos = array of BetaAllowedInferenceGeo`

        - `"global"`

        - `"us"`

      - `"unrestricted"`

    - `default_inference_geo: "global" or "us"`

      Default inference geo applied when requests omit the parameter.

      - `"global"`

      - `"us"`

    - `workspace_geo: "us"`

      Geographic region for workspace data storage. Immutable after creation.

  - `display_color: string`

    Hex color code representing the Workspace in the Anthropic Console.

  - `external_key_id: string or null`

    ID of the customer-managed encryption key (CMEK) configuration to use for this
    Workspace. Setting this field requires CMEK to be enabled for your
    organization. When set, data stored for this Workspace is encrypted with the
    referenced key. Create key configurations with the External Keys API. On
    Claude Platform on AWS the value for an AWS KMS key is the key's ARN, and your
    organization's own key must be a single-Region key in the same Region as the
    Workspace. If that key is outside the Workspace's AWS account, it can be attached
    only by updating an active Workspace. On that platform the key is validated
    against this Workspace when it is attached, so a key-policy problem is reported
    as an error on this request. This field is write-once: once a key is attached to
    a Workspace it cannot be detached or replaced. To rotate key material, rotate
    the underlying key on your cloud KMS; the `external_key_id` stays the same.

  - `name: string`

    Name of the Workspace.

  - `tags: map[string]`

    User-defined tags as string key-value pairs. Keys may not begin with `anthropic`.

  - `user_profile_id: string or null`

    ID of the user profile attached to the Workspace, or null if it has none. Every inference request through a Workspace that has a user profile must name that profile.

  - `inference_data_privacy: optional BetaInferenceDataPrivacy`

    Where the Workspace's retained inference data and transcript copies go, and whether Anthropic's human review applies. The API returns this object only if you send `efs-2026-10-01` in the `anthropic-beta` header. The object includes `safeguards_storage` even if your organization doesn't have External Storage enabled. Each of the object's other fields appears only if the corresponding feature is enabled.

    - `human_review: optional BetaAnthropicHumanReview`

      The Workspace's human review setting. Human review is off only while this is `disabled` and Anthropic's approval stands.

      - `type: "disabled" or "enabled"`

        - `"disabled"`

        - `"enabled"`

    - `safeguards_storage: optional BetaStorageMember`

      Where the data Anthropic's safeguards systems retain for the Workspace goes. `external` sends it to the External Storage that `external_storage_id` names. `internal` means no External Storage: it goes to Anthropic's storage or, on a cloud provider's platform, to that provider's storage. `none` means that the organization's zero data retention applies, even if External Storage is still attached. A recent change may not have taken effect yet.

      - `BetaInternalStorage object`

        No External Storage for this purpose.

        - `type: "internal"`

          default: internal

      - `BetaExternalStorageMember object`

        The organization's External Storage that `external_storage_id` names.

        - `type: "external"`

          default: external

        - `external_storage_id: string`

          The External Storage ID, which starts with `estrg_`. Through Claude Platform on AWS, storage whose `provider_config.type` is `aws` has its bucket ARN as its ID instead: `arn:<partition>:s3:::<bucket_name>`, where `<partition>` is the partition of the bucket's region.

      - `BetaNoStorage object`

        The organization's zero data retention applies. For `safeguards_storage` only.

        - `type: "none"`

          default: none

    - `transcripts_storage: optional BetaStorageMember`

      Where copies of the Workspace's transcripts and its cases (Anthropic's safety findings about those transcripts) go. `external` sends them to the External Storage that `external_storage_id` names. `internal` means no External Storage, so no copies are made. A recent change may not have taken effect yet.

#### Errors

Any method can also return the general [HTTP errors](https://platform.claude.com/docs/en/api/errors?sdk=http).

Each code below is the value of `error.details.error_code` in the response body.

- `access_transparency_required` (HTTP status 400)

  The request needs Access Transparency, which is off, and can't turn it on. The error's `message` says what to do next.

- `approval_required` (HTTP status 400)

  Turning human review off needs Anthropic's approval for the organization, and the organization doesn't have it. Contact Anthropic support to request approval.

- `baa_confirmation_required` (HTTP status 400)

  The organization has a Business Associate Agreement (BAA), which does not cover Enterprise Frontier Safeguards, so the request changed nothing. Make the change in the Claude Console and confirm that no protected health information (PHI) will be sent to the Workspace.

- `external_key_validation_failed` (HTTP status 400)

  The External Key failed Anthropic's validation, so the request was refused. The message gives the reason, if there is one.

- `external_key_validation_timed_out` (HTTP status 400)

  Anthropic's validation of the External Key did not finish in time, so the request was refused. Wait a moment, then send the request again.

- `external_storage_not_available` (HTTP status 400)

  External Storage isn't available for this Workspace, so only `internal` storage is accepted. The error's `message` says why.

- `grant_required` (HTTP status 400)

  Anthropic has not approved External Storage for the organization, for the Workspace or, for storage bound to a user profile, for that user profile. Contact your Anthropic account team.

- `human_review_not_available` (HTTP status 400)

  Human review can't be set as requested on this Workspace, so the request changed nothing. The error's `message` says what to do instead.

- `human_review_on_with_external_storage` (HTTP status 400)

  The request would leave the Workspace with `inference_data_privacy.safeguards_storage` set to External Storage and `inference_data_privacy.human_review` enabled. Anthropic doesn't offer human review of data in a customer's own storage. Set `human_review` to `disabled`, or `safeguards_storage` to `internal`.

- `invalid_storage_arn` (HTTP status 400)

  On Claude Platform on AWS, the External Storage ID in the request is neither a bucket ARN nor an `estrg_` ID, or is the `estrg_` ID of AWS storage. Name AWS storage by its bucket ARN, `arn:<partition>:s3:::<bucket_name>`, which responses return as its `id`.

- `key_profile_mismatch` (HTTP status 400)

  After this request, the External Key and the Workspace would not have the same user profile. A key and its Workspace must have the same user profile, or both have none.

- `organization_not_eligible` (HTTP status 400)

  The feature isn't offered to this organization. The error's `message` names the kind of organization or, when it names none, says to contact your Anthropic account team.

- `storage_capacity_reached` (HTTP status 400)

  Anthropic has no room for this External Storage at the moment. Contact your Anthropic account team.

- `storage_not_attachable` (HTTP status 400)

  This External Storage can't be attached to the setting named in `field`. The error's `message` says why.

- `storage_profile_mismatch` (HTTP status 400)

  The Workspace's storage and its user profile don't match: the Workspace and its storage must have the same user profile, or both have none.

- `storage_verification_failed` (HTTP status 400)

  The External Storage failed verification, so the request changed nothing. `failed_checks` lists what to fix.

- `transcripts_storage_required` (HTTP status 400)

  The request would leave the Workspace with `inference_data_privacy.human_review` disabled and `inference_data_privacy.transcripts_storage` not set to External Storage. With human review disabled, the organization reviews its own flagged requests, and for this Workspace it can receive them only in that storage.

- `user_profile_not_found` (HTTP status 400)

  The request depends on a user profile that does not exist in the organization or is no longer active. The request either names this user profile by ID, or names a resource, such as an External Key, that is bound to it.

- `workspace_policy_violation` (HTTP status 400)

  The request breaks the organization's Workspace Policy. The message says which rule it broke; an organization admin can see and change the policy in the Console.

- `sandbox_egress_restricted` (HTTP status 403)

  The request came from a Claude sandbox with restricted network access, which is not allowed to make this request. Send it from outside the sandbox, or from a sandbox with unrestricted network access.

- `external_key_changed` (HTTP status 409)

  The external key changed while the request was validating it. Send the request again.

- `authorization_check_unavailable` (HTTP status 503)

  One of the organization's approvals from Anthropic could not be read right now, so nothing was done. Retry, after the `Retry-After` delay if the response gives one.

- `workspace_created_incomplete` (HTTP status 503)

  The Workspace was created, but some of what the request asked for did not take effect, or may not have. Don't send the create again. The error's `message` says what to do with the Workspace at `workspace_id`.

#### Example

```bash
curl https://api.anthropic.com/v1/organizations/workspaces \
    -H 'Content-Type: application/json' \
    -H 'anthropic-version: 2026-10-21' \
    -H "Authorization: Bearer $ANTHROPIC_API_KEY" \
    -d '{
          "name": "Workspace Name",
          "display_color": "#6C5BB9",
          "external_key_id": "ekey_01SDCCSbTxrXDpWc1phhtcfK",
          "tags": {
            "env": "prod",
            "team": "platform"
          },
          "user_profile_id": "uprof_01SDCCSbTxrXDpWc1phhtcfK"
        }'
```

##### Response (200)

```json
{
  "id": "wrkspc_01AbCdEfGhJkLmNpQrStUvWx",
  "archived_at": "2024-11-01T23:59:27.427722Z",
  "compartment_id": "f8a7b6c5-4d3e-4f1a-8b9c-0d1e2f3a4b5c",
  "created_at": "2024-10-30T23:58:27.427722Z",
  "data_residency": {
    "allowed_inference_geos": "unrestricted",
    "default_inference_geo": "global",
    "workspace_geo": "us"
  },
  "display_color": "#6C5BB9",
  "external_key_id": "ekey_01SDCCSbTxrXDpWc1phhtcfK",
  "name": "Workspace Name",
  "tags": {
    "env": "prod",
    "team": "platform"
  },
  "type": "workspace",
  "user_profile_id": "uprof_01SDCCSbTxrXDpWc1phhtcfK",
  "inference_data_privacy": {
    "human_review": {
      "type": "disabled"
    },
    "safeguards_storage": {
      "type": "internal"
    },
    "transcripts_storage": {
      "type": "internal"
    }
  }
}
```

#### Example (Claude Platform on AWS)

```bash
curl https://aws-external-anthropic.$AWS_REGION.api.aws/v1/organizations/workspaces \
    -H 'Content-Type: application/json' \
    -H 'anthropic-version: 2026-10-21' \
    --aws-sigv4 "aws:amz:$AWS_REGION:aws-external-anthropic" \
    --user "$AWS_ACCESS_KEY_ID:$AWS_SECRET_ACCESS_KEY" \
    -H "x-amz-security-token: $AWS_SESSION_TOKEN" \
    -H "anthropic-workspace-id: $ANTHROPIC_AWS_WORKSPACE_ID" \
    -d '{
          "name": "Workspace Name",
          "display_color": "#6C5BB9",
          "external_key_id": "ekey_01SDCCSbTxrXDpWc1phhtcfK",
          "tags": {
            "env": "prod",
            "team": "platform"
          },
          "user_profile_id": "uprof_01SDCCSbTxrXDpWc1phhtcfK"
        }'
```

#### Example (Google Cloud, Anthropic managed)

```bash
curl https://claude.googleapis.com/v1/projects/$ANTHROPIC_GOOGLE_CLOUD_PROJECT/locations/global/claudeOrganization/invoke/v1/organizations/workspaces \
    -H 'Content-Type: application/json' \
    -H 'anthropic-version: 2026-10-21' \
    -H "Authorization: Bearer $(gcloud auth application-default print-access-token)" \
    -d '{
          "name": "Workspace Name",
          "display_color": "#6C5BB9",
          "external_key_id": "ekey_01SDCCSbTxrXDpWc1phhtcfK",
          "tags": {
            "env": "prod",
            "team": "platform"
          },
          "user_profile_id": "uprof_01SDCCSbTxrXDpWc1phhtcfK"
        }'
```

### Get Workspace

**GET** `/v1/organizations/workspaces/{workspace_id}`

Get Workspace

#### Path parameters

- `workspace_id: string`

  ID of the Workspace.

#### Headers

- `"anthropic-version": optional string`

  The version of the Claude API you want to use.

  Read more about versioning and our version history [here](https://platform.claude.com/docs/en/api/versioning?sdk=http).

- `"anthropic-beta": optional array of AnthropicBeta`

  Optional. Send `efs-2026-10-01` in this header to use this endpoint's beta features: additional parameters, accepted values and response fields.

  - `string`

  - `"computer-use-2024-10-22"`

  - `"computer-use-2025-01-24"`

  - `"output-128k-2025-02-19"`

  - `"mcp-client-2025-04-04"`

  - `"mcp-client-2025-11-20"`

  - `"dev-full-thinking-2025-05-14"`

  - `"interleaved-thinking-2025-05-14"`

  - `"code-execution-2025-05-22"`

  - `"context-1m-2025-08-07"`

  - `"context-management-2025-06-27"`

  - `"model-context-window-exceeded-2025-08-26"`

  - `"fast-mode-2026-02-01"`

  - `"output-300k-2026-03-24"`

  - `"user-profiles-2026-03-24"`

  - `"user-profiles-2026-08-18"`

  - `"user-profiles-2026-09-04"`

  - `"advisor-tool-2026-03-01"`

  - `"managed-agents-2026-04-01"`

  - `"dreaming-2026-04-21"`

  - `"thinking-token-count-2026-05-13"`

  - `"server-side-fallback-2026-06-01"`

  - `"server-side-fallback-2026-07-01"`

  - `"fallback-credit-2026-06-01"`

  - `"fallback-credit-2026-07-01"`

  - `"agent-memory-2026-07-22"`

  - `"mid-conversation-tool-changes-2026-07-01"`

  - `"compact-2026-01-12"`

  - `"computer-use-2025-11-24"`

  - `"mcp-tunnels-2026-06-22"`

  - `"structured-outputs-2025-11-13"`

  - `"task-budgets-2026-03-13"`

  - `"thinking-display-updates-2026-08-18"`

  - `"mid-conversation-output-config-2026-07-01"`

  - `"thinking-binding-controls-2026-08-01"`

  - `"mid-conversation-system-clear-at-2026-08-21"`

  - `"compact-2026-09-04"`

  - `"inline-tools-2026-09-15"`

  - `"mcp-client-2026-09-15"`

  - `"ce-plugins-2026-09-01"`

  - `"spend-limit-reads-2026-09-26"`

  - `"telemetry-destinations-2026-08-11"`

  - `"webhooks-2026-10-07"`

  - `"admin-user-sign-out-2026-10-08"`

  - `"message-threads-2026-08-12"`

  - `"analytics-usage-cost-2026-08-24"`

  - `"experimental-claude-tag-2026-10-21"`

  - `"admin-ip-allowlist-2026-10-22"`

  - `"ce-claude-code-managed-settings-2026-10-06"`

  - `"ce-connectors-2026-09-16"`

  - `"ce-project-tags-2026-10-09"`

  - `"efs-2026-10-01"`

  - `"google-managed-data-controls-2026-09-01"`

  - `"mcp-client-2026-11-21"`

  - `"platform-efs-attestation-2026-11-05"`

  - `"resumption-2026-10-08"`

  - `"thinking-display-titles-2026-12-01"`

  - `"user-profiles-billing-2026-10-01"`

#### Returns

- `BetaWorkspace object`

  - `type: "workspace"`

    Object type.

    For Workspaces, this is always `"workspace"`.

    default: workspace

  - `id: string`

    ID of the Workspace.

  - `archived_at: string or null`

    RFC 3339 datetime string indicating when the Workspace was archived, or `null` if the Workspace is not archived.

    format: date-time

  - `compartment_id: string`

    Identifier for this Workspace's encryption compartment. When you configure an
    AWS KMS customer-managed encryption key (CMEK) that isn't bound to a user
    profile, reference this value in your KMS key-policy condition so the key is
    scoped to this compartment. On GCP and Azure, Anthropic enforces the compartment
    binding automatically; you do not need to reference this value in your key
    configuration. See the CMEK integration guide for the required key
    configuration; unless your organization is on Claude Platform on AWS, it
    includes a separate value used during key validation. On Claude Platform on AWS
    there is no separate validation value: your organization's own key is validated
    against this Workspace's own value when it is attached, so if its key policy
    uses the compartment condition, add this value to it before attaching the key.

  - `created_at: string`

    RFC 3339 datetime string indicating when the Workspace was created.

    format: date-time

  - `data_residency: BetaDataResidency`

    Data residency configuration.

    - `allowed_inference_geos: array of BetaAllowedInferenceGeo or "unrestricted"`

      Permitted inference geo values. 'unrestricted' means all geos are allowed.

      - `Geos = array of BetaAllowedInferenceGeo`

        - `"global"`

        - `"us"`

      - `"unrestricted"`

    - `default_inference_geo: "global" or "us"`

      Default inference geo applied when requests omit the parameter.

      - `"global"`

      - `"us"`

    - `workspace_geo: "us"`

      Geographic region for workspace data storage. Immutable after creation.

  - `display_color: string`

    Hex color code representing the Workspace in the Anthropic Console.

  - `external_key_id: string or null`

    ID of the customer-managed encryption key (CMEK) configuration to use for this
    Workspace. Setting this field requires CMEK to be enabled for your
    organization. When set, data stored for this Workspace is encrypted with the
    referenced key. Create key configurations with the External Keys API. On
    Claude Platform on AWS the value for an AWS KMS key is the key's ARN, and your
    organization's own key must be a single-Region key in the same Region as the
    Workspace. If that key is outside the Workspace's AWS account, it can be attached
    only by updating an active Workspace. On that platform the key is validated
    against this Workspace when it is attached, so a key-policy problem is reported
    as an error on this request. This field is write-once: once a key is attached to
    a Workspace it cannot be detached or replaced. To rotate key material, rotate
    the underlying key on your cloud KMS; the `external_key_id` stays the same.

  - `name: string`

    Name of the Workspace.

  - `tags: map[string]`

    User-defined tags as string key-value pairs. Keys may not begin with `anthropic`.

  - `user_profile_id: string or null`

    ID of the user profile attached to the Workspace, or null if it has none. Every inference request through a Workspace that has a user profile must name that profile.

  - `inference_data_privacy: optional BetaInferenceDataPrivacy`

    Where the Workspace's retained inference data and transcript copies go, and whether Anthropic's human review applies. The API returns this object only if you send `efs-2026-10-01` in the `anthropic-beta` header. The object includes `safeguards_storage` even if your organization doesn't have External Storage enabled. Each of the object's other fields appears only if the corresponding feature is enabled.

    - `human_review: optional BetaAnthropicHumanReview`

      The Workspace's human review setting. Human review is off only while this is `disabled` and Anthropic's approval stands.

      - `type: "disabled" or "enabled"`

        - `"disabled"`

        - `"enabled"`

    - `safeguards_storage: optional BetaStorageMember`

      Where the data Anthropic's safeguards systems retain for the Workspace goes. `external` sends it to the External Storage that `external_storage_id` names. `internal` means no External Storage: it goes to Anthropic's storage or, on a cloud provider's platform, to that provider's storage. `none` means that the organization's zero data retention applies, even if External Storage is still attached. A recent change may not have taken effect yet.

      - `BetaInternalStorage object`

        No External Storage for this purpose.

        - `type: "internal"`

          default: internal

      - `BetaExternalStorageMember object`

        The organization's External Storage that `external_storage_id` names.

        - `type: "external"`

          default: external

        - `external_storage_id: string`

          The External Storage ID, which starts with `estrg_`. Through Claude Platform on AWS, storage whose `provider_config.type` is `aws` has its bucket ARN as its ID instead: `arn:<partition>:s3:::<bucket_name>`, where `<partition>` is the partition of the bucket's region.

      - `BetaNoStorage object`

        The organization's zero data retention applies. For `safeguards_storage` only.

        - `type: "none"`

          default: none

    - `transcripts_storage: optional BetaStorageMember`

      Where copies of the Workspace's transcripts and its cases (Anthropic's safety findings about those transcripts) go. `external` sends them to the External Storage that `external_storage_id` names. `internal` means no External Storage, so no copies are made. A recent change may not have taken effect yet.

#### Example

```bash
curl https://api.anthropic.com/v1/organizations/workspaces/$WORKSPACE_ID \
    -H 'anthropic-version: 2026-10-21' \
    -H "Authorization: Bearer $ANTHROPIC_API_KEY"
```

##### Response (200)

```json
{
  "id": "wrkspc_01AbCdEfGhJkLmNpQrStUvWx",
  "archived_at": "2024-11-01T23:59:27.427722Z",
  "compartment_id": "f8a7b6c5-4d3e-4f1a-8b9c-0d1e2f3a4b5c",
  "created_at": "2024-10-30T23:58:27.427722Z",
  "data_residency": {
    "allowed_inference_geos": "unrestricted",
    "default_inference_geo": "global",
    "workspace_geo": "us"
  },
  "display_color": "#6C5BB9",
  "external_key_id": "ekey_01SDCCSbTxrXDpWc1phhtcfK",
  "name": "Workspace Name",
  "tags": {
    "env": "prod",
    "team": "platform"
  },
  "type": "workspace",
  "user_profile_id": "uprof_01SDCCSbTxrXDpWc1phhtcfK",
  "inference_data_privacy": {
    "human_review": {
      "type": "disabled"
    },
    "safeguards_storage": {
      "type": "internal"
    },
    "transcripts_storage": {
      "type": "internal"
    }
  }
}
```

#### Example (Claude Platform on AWS)

```bash
curl https://aws-external-anthropic.$AWS_REGION.api.aws/v1/organizations/workspaces/$WORKSPACE_ID \
    -H 'anthropic-version: 2026-10-21' \
    --aws-sigv4 "aws:amz:$AWS_REGION:aws-external-anthropic" \
    --user "$AWS_ACCESS_KEY_ID:$AWS_SECRET_ACCESS_KEY" \
    -H "x-amz-security-token: $AWS_SESSION_TOKEN" \
    -H "anthropic-workspace-id: $ANTHROPIC_AWS_WORKSPACE_ID"
```

#### Example (Google Cloud, Anthropic managed)

```bash
curl https://claude.googleapis.com/v1/projects/$ANTHROPIC_GOOGLE_CLOUD_PROJECT/locations/global/claudeOrganization/invoke/v1/organizations/workspaces/$WORKSPACE_ID \
    -H 'anthropic-version: 2026-10-21' \
    -H "Authorization: Bearer $(gcloud auth application-default print-access-token)"
```

### Update Workspace

**POST** `/v1/organizations/workspaces/{workspace_id}`

Update Workspace

#### Path parameters

- `workspace_id: string`

#### Headers

- `"anthropic-version": optional string`

  The version of the Claude API you want to use.

  Read more about versioning and our version history [here](https://platform.claude.com/docs/en/api/versioning?sdk=http).

- `"anthropic-beta": optional array of AnthropicBeta`

  Optional. Send `efs-2026-10-01` in this header to use this endpoint's beta features: additional parameters, accepted values and response fields.

  - `string`

  - `"computer-use-2024-10-22"`

  - `"computer-use-2025-01-24"`

  - `"output-128k-2025-02-19"`

  - `"mcp-client-2025-04-04"`

  - `"mcp-client-2025-11-20"`

  - `"dev-full-thinking-2025-05-14"`

  - `"interleaved-thinking-2025-05-14"`

  - `"code-execution-2025-05-22"`

  - `"context-1m-2025-08-07"`

  - `"context-management-2025-06-27"`

  - `"model-context-window-exceeded-2025-08-26"`

  - `"fast-mode-2026-02-01"`

  - `"output-300k-2026-03-24"`

  - `"user-profiles-2026-03-24"`

  - `"user-profiles-2026-08-18"`

  - `"user-profiles-2026-09-04"`

  - `"advisor-tool-2026-03-01"`

  - `"managed-agents-2026-04-01"`

  - `"dreaming-2026-04-21"`

  - `"thinking-token-count-2026-05-13"`

  - `"server-side-fallback-2026-06-01"`

  - `"server-side-fallback-2026-07-01"`

  - `"fallback-credit-2026-06-01"`

  - `"fallback-credit-2026-07-01"`

  - `"agent-memory-2026-07-22"`

  - `"mid-conversation-tool-changes-2026-07-01"`

  - `"compact-2026-01-12"`

  - `"computer-use-2025-11-24"`

  - `"mcp-tunnels-2026-06-22"`

  - `"structured-outputs-2025-11-13"`

  - `"task-budgets-2026-03-13"`

  - `"thinking-display-updates-2026-08-18"`

  - `"mid-conversation-output-config-2026-07-01"`

  - `"thinking-binding-controls-2026-08-01"`

  - `"mid-conversation-system-clear-at-2026-08-21"`

  - `"compact-2026-09-04"`

  - `"inline-tools-2026-09-15"`

  - `"mcp-client-2026-09-15"`

  - `"ce-plugins-2026-09-01"`

  - `"spend-limit-reads-2026-09-26"`

  - `"telemetry-destinations-2026-08-11"`

  - `"webhooks-2026-10-07"`

  - `"admin-user-sign-out-2026-10-08"`

  - `"message-threads-2026-08-12"`

  - `"analytics-usage-cost-2026-08-24"`

  - `"experimental-claude-tag-2026-10-21"`

  - `"admin-ip-allowlist-2026-10-22"`

  - `"ce-claude-code-managed-settings-2026-10-06"`

  - `"ce-connectors-2026-09-16"`

  - `"ce-project-tags-2026-10-09"`

  - `"efs-2026-10-01"`

  - `"google-managed-data-controls-2026-09-01"`

  - `"mcp-client-2026-11-21"`

  - `"platform-efs-attestation-2026-11-05"`

  - `"resumption-2026-10-08"`

  - `"thinking-display-titles-2026-12-01"`

  - `"user-profiles-billing-2026-10-01"`

#### Body parameters

- `data_residency: optional BetaDataResidencyUpdateConfig or null`

  Data residency configuration for the workspace.

  - `allowed_inference_geos: optional array of BetaAllowedInferenceGeo or "unrestricted" or null`

    Permitted inference geo values. Use 'unrestricted' to allow all geos, or a list of specific geos.

    - `Geos = array of BetaAllowedInferenceGeo`

      - `"global"`

      - `"us"`

    - `"unrestricted"`

  - `default_inference_geo: optional "global" or "us" or null`

    Default inference geo applied when requests omit the parameter. Must be a member of `allowed_inference_geos` unless `allowed_inference_geos` is `"unrestricted"`.

    - `"global"`

    - `"us"`

- `display_color: optional string`

  Hex color code representing the Workspace in the Anthropic Console.

  maxLength: 7, pattern: ^#[0-9A-Fa-f]{6}$

- `external_key_id: optional string`

  ID of the customer-managed encryption key (CMEK) configuration to use for this
  Workspace. Setting this field requires CMEK to be enabled for your
  organization. When set, data stored for this Workspace is encrypted with the
  referenced key. Create key configurations with the External Keys API. On
  Claude Platform on AWS the value for an AWS KMS key is the key's ARN, and your
  organization's own key must be a single-Region key in the same Region as the
  Workspace. If that key is outside the Workspace's AWS account, it can be attached
  only by updating an active Workspace. On that platform the key is validated
  against this Workspace when it is attached, so a key-policy problem is reported
  as an error on this request. This field is write-once: once a key is attached to
  a Workspace it cannot be detached or replaced. To rotate key material, rotate
  the underlying key on your cloud KMS; the `external_key_id` stays the same.

- `inference_data_privacy: optional BetaInferenceDataPrivacyUpdateParam`

  Changes to where the Workspace's retained inference data and transcript copies go, and to whether Anthropic's human review applies. Requires the `efs-2026-10-01` `anthropic-beta` value. An omitted member is unchanged. Cannot be null. To set this field, use an OAuth token or an API key that belongs to a user or a service account. An Admin API key can only set `safeguards_storage` to `none`, and only if the organization is on zero data retention and the change doesn't detach storage.

  - `human_review: optional BetaAnthropicHumanReviewParam`

    Whether Anthropic's human review applies to the Workspace from now on. `disabled` needs Anthropic's approval. When omitted, unchanged. Cannot be null.

    - `type: "disabled" or "enabled"`

      - `"disabled"`

      - `"enabled"`

  - `safeguards_storage: optional BetaStorageMemberParam`

    Where the data Anthropic's safeguards systems retain for the Workspace goes once the change takes effect. `external` sends it to the External Storage that `external_storage_id` names. `internal` means no External Storage: it goes to Anthropic's storage or, on a cloud provider's platform, to that provider's storage. Organizations with zero data retention must use the Console to change to `internal`. For these organizations, `none` turns retention off and detaches this field's External Storage, while changing to `external` turns retention on. If an existing Workspace can't change to `external`, create a new one with that storage. When omitted, unchanged. Cannot be null.

    - `BetaInternalStorageParam object`

      No External Storage for this purpose.

      - `type: "internal"`

    - `BetaExternalStorageMemberParam object`

      The organization's External Storage that `external_storage_id` names.

      - `type: "external"`

      - `external_storage_id: string`

        The External Storage ID, which starts with `estrg_`. Through Claude Platform on AWS, storage whose `provider_config.type` is `aws` has its bucket ARN as its ID instead: `arn:<partition>:s3:::<bucket_name>`, where `<partition>` is the partition of the bucket's region.

    - `BetaNoStorageParam object`

      The organization's zero data retention applies. For `safeguards_storage` only.

      - `type: "none"`

  - `transcripts_storage: optional BetaStorageMemberParam`

    Where copies of the Workspace's transcripts and its cases (Anthropic's safety findings about those transcripts) go once the change takes effect. `external` sends them to the External Storage that `external_storage_id` names. `internal` means no External Storage, so no more copies are made. When omitted, unchanged. Cannot be null.

- `name: optional string`

  Name of the Workspace.

  minLength: 1, maxLength: 255

- `tags: optional map[string] or null`

  User-defined tags as string key-value pairs. Keys may not begin with `anthropic`.

- `user_profile_id: optional string`

  ID of a user profile to attach to the Workspace. Every inference request through the Workspace must then name this user profile; the API rejects a request that names none or a different one. Once set, it can't be replaced or removed (sending the same ID again changes nothing), and the user profile can't be deleted until every Workspace that has it is archived. It can't be set on a Workspace whose External Key isn't bound to this user profile. The default Workspace can't have a user profile.

#### Returns

- `BetaWorkspace object`

  - `type: "workspace"`

    Object type.

    For Workspaces, this is always `"workspace"`.

    default: workspace

  - `id: string`

    ID of the Workspace.

  - `archived_at: string or null`

    RFC 3339 datetime string indicating when the Workspace was archived, or `null` if the Workspace is not archived.

    format: date-time

  - `compartment_id: string`

    Identifier for this Workspace's encryption compartment. When you configure an
    AWS KMS customer-managed encryption key (CMEK) that isn't bound to a user
    profile, reference this value in your KMS key-policy condition so the key is
    scoped to this compartment. On GCP and Azure, Anthropic enforces the compartment
    binding automatically; you do not need to reference this value in your key
    configuration. See the CMEK integration guide for the required key
    configuration; unless your organization is on Claude Platform on AWS, it
    includes a separate value used during key validation. On Claude Platform on AWS
    there is no separate validation value: your organization's own key is validated
    against this Workspace's own value when it is attached, so if its key policy
    uses the compartment condition, add this value to it before attaching the key.

  - `created_at: string`

    RFC 3339 datetime string indicating when the Workspace was created.

    format: date-time

  - `data_residency: BetaDataResidency`

    Data residency configuration.

    - `allowed_inference_geos: array of BetaAllowedInferenceGeo or "unrestricted"`

      Permitted inference geo values. 'unrestricted' means all geos are allowed.

      - `Geos = array of BetaAllowedInferenceGeo`

        - `"global"`

        - `"us"`

      - `"unrestricted"`

    - `default_inference_geo: "global" or "us"`

      Default inference geo applied when requests omit the parameter.

      - `"global"`

      - `"us"`

    - `workspace_geo: "us"`

      Geographic region for workspace data storage. Immutable after creation.

  - `display_color: string`

    Hex color code representing the Workspace in the Anthropic Console.

  - `external_key_id: string or null`

    ID of the customer-managed encryption key (CMEK) configuration to use for this
    Workspace. Setting this field requires CMEK to be enabled for your
    organization. When set, data stored for this Workspace is encrypted with the
    referenced key. Create key configurations with the External Keys API. On
    Claude Platform on AWS the value for an AWS KMS key is the key's ARN, and your
    organization's own key must be a single-Region key in the same Region as the
    Workspace. If that key is outside the Workspace's AWS account, it can be attached
    only by updating an active Workspace. On that platform the key is validated
    against this Workspace when it is attached, so a key-policy problem is reported
    as an error on this request. This field is write-once: once a key is attached to
    a Workspace it cannot be detached or replaced. To rotate key material, rotate
    the underlying key on your cloud KMS; the `external_key_id` stays the same.

  - `name: string`

    Name of the Workspace.

  - `tags: map[string]`

    User-defined tags as string key-value pairs. Keys may not begin with `anthropic`.

  - `user_profile_id: string or null`

    ID of the user profile attached to the Workspace, or null if it has none. Every inference request through a Workspace that has a user profile must name that profile.

  - `inference_data_privacy: optional BetaInferenceDataPrivacy`

    Where the Workspace's retained inference data and transcript copies go, and whether Anthropic's human review applies. The API returns this object only if you send `efs-2026-10-01` in the `anthropic-beta` header. The object includes `safeguards_storage` even if your organization doesn't have External Storage enabled. Each of the object's other fields appears only if the corresponding feature is enabled.

    - `human_review: optional BetaAnthropicHumanReview`

      The Workspace's human review setting. Human review is off only while this is `disabled` and Anthropic's approval stands.

      - `type: "disabled" or "enabled"`

        - `"disabled"`

        - `"enabled"`

    - `safeguards_storage: optional BetaStorageMember`

      Where the data Anthropic's safeguards systems retain for the Workspace goes. `external` sends it to the External Storage that `external_storage_id` names. `internal` means no External Storage: it goes to Anthropic's storage or, on a cloud provider's platform, to that provider's storage. `none` means that the organization's zero data retention applies, even if External Storage is still attached. A recent change may not have taken effect yet.

      - `BetaInternalStorage object`

        No External Storage for this purpose.

        - `type: "internal"`

          default: internal

      - `BetaExternalStorageMember object`

        The organization's External Storage that `external_storage_id` names.

        - `type: "external"`

          default: external

        - `external_storage_id: string`

          The External Storage ID, which starts with `estrg_`. Through Claude Platform on AWS, storage whose `provider_config.type` is `aws` has its bucket ARN as its ID instead: `arn:<partition>:s3:::<bucket_name>`, where `<partition>` is the partition of the bucket's region.

      - `BetaNoStorage object`

        The organization's zero data retention applies. For `safeguards_storage` only.

        - `type: "none"`

          default: none

    - `transcripts_storage: optional BetaStorageMember`

      Where copies of the Workspace's transcripts and its cases (Anthropic's safety findings about those transcripts) go. `external` sends them to the External Storage that `external_storage_id` names. `internal` means no External Storage, so no copies are made. A recent change may not have taken effect yet.

#### Errors

Any method can also return the general [HTTP errors](https://platform.claude.com/docs/en/api/errors?sdk=http).

Each code below is the value of `error.details.error_code` in the response body.

- `access_transparency_required` (HTTP status 400)

  The request needs Access Transparency, which is off, and can't turn it on. The error's `message` says what to do next.

- `approval_required` (HTTP status 400)

  Turning human review off needs Anthropic's approval for the organization, and the organization doesn't have it. Contact Anthropic support to request approval.

- `baa_confirmation_required` (HTTP status 400)

  The organization has a Business Associate Agreement (BAA), which does not cover Enterprise Frontier Safeguards, so the request changed nothing. Make the change in the Claude Console and confirm that no protected health information (PHI) will be sent to the Workspace.

- `external_key_validation_failed` (HTTP status 400)

  The External Key failed Anthropic's validation, so the request was refused. The message gives the reason, if there is one.

- `external_key_validation_timed_out` (HTTP status 400)

  Anthropic's validation of the External Key did not finish in time, so the request was refused. Wait a moment, then send the request again.

- `external_storage_not_available` (HTTP status 400)

  External Storage isn't available for this Workspace, so only `internal` storage is accepted. The error's `message` says why.

- `grant_required` (HTTP status 400)

  Anthropic has not approved External Storage for the organization, for the Workspace or, for storage bound to a user profile, for that user profile. Contact your Anthropic account team.

- `human_review_not_available` (HTTP status 400)

  Human review can't be set as requested on this Workspace, so the request changed nothing. The error's `message` says what to do instead.

- `human_review_on_with_external_storage` (HTTP status 400)

  The request would leave the Workspace with `inference_data_privacy.safeguards_storage` set to External Storage and `inference_data_privacy.human_review` enabled. Anthropic doesn't offer human review of data in a customer's own storage. Set `human_review` to `disabled`, or `safeguards_storage` to `internal`.

- `invalid_storage_arn` (HTTP status 400)

  On Claude Platform on AWS, the External Storage ID in the request is neither a bucket ARN nor an `estrg_` ID, or is the `estrg_` ID of AWS storage. Name AWS storage by its bucket ARN, `arn:<partition>:s3:::<bucket_name>`, which responses return as its `id`.

- `key_profile_mismatch` (HTTP status 400)

  After this request, the External Key and the Workspace would not have the same user profile. A key and its Workspace must have the same user profile, or both have none.

- `organization_not_eligible` (HTTP status 400)

  The feature isn't offered to this organization. The error's `message` names the kind of organization or, when it names none, says to contact your Anthropic account team.

- `storage_attach_limit_reached` (HTTP status 400)

  The Workspace has reached its limit of 100 different External Storage resources attached over its lifetime. Detached storage counts toward the limit until it is deleted.

- `storage_capacity_reached` (HTTP status 400)

  Anthropic has no room for this External Storage at the moment. Contact your Anthropic account team.

- `storage_not_attachable` (HTTP status 400)

  This External Storage can't be attached to the setting named in `field`. The error's `message` says why.

- `storage_profile_mismatch` (HTTP status 400)

  The Workspace's storage and its user profile don't match: the Workspace and its storage must have the same user profile, or both have none.

- `storage_profile_still_required` (HTTP status 400)

  This storage is bound to a different user profile from storage the Workspace has attached, or from active or draining storage it once had for safeguards data. Detaching storage the Workspace uses only for transcripts clears this. Detaching safeguards storage doesn't, so use a new Workspace instead.

- `storage_verification_failed` (HTTP status 400)

  The External Storage failed verification, so the request changed nothing. `failed_checks` lists what to fix.

- `transcripts_storage_required` (HTTP status 400)

  The request would leave the Workspace with `inference_data_privacy.human_review` disabled and `inference_data_privacy.transcripts_storage` not set to External Storage. With human review disabled, the organization reviews its own flagged requests, and for this Workspace it can receive them only in that storage.

- `user_profile_cleared` (HTTP status 400)

  An earlier delete of a user profile removed it from the Workspace, and a user profile can't be attached to that Workspace again. Create a new Workspace for the user profile.

- `user_profile_not_found` (HTTP status 400)

  The request depends on a user profile that does not exist in the organization or is no longer active. The request either names this user profile by ID, or names a resource, such as an External Key, that is bound to it.

- `workspace_policy_violation` (HTTP status 400)

  The request breaks the organization's Workspace Policy. The message says which rule it broke; an organization admin can see and change the policy in the Console.

- `sandbox_egress_restricted` (HTTP status 403)

  The request came from a Claude sandbox with restricted network access, which is not allowed to make this request. Send it from outside the sandbox, or from a sandbox with unrestricted network access.

- `external_key_changed` (HTTP status 409)

  The external key changed while the request was validating it. Send the request again.

- `storage_changed_concurrently` (HTTP status 409)

  Another request changed this storage setting while this one was running, so this request left it as it is. Read the Workspace and send the request again if you still want the change.

- `workspace_changed_concurrently` (HTTP status 409)

  Another request changed the Workspace, so this request left the setting named in `field` as it is. The error's `message` says which of this request's other changes are in place. Read the Workspace and send the request again if you still want the change.

- `authorization_check_unavailable` (HTTP status 503)

  One of the organization's approvals from Anthropic could not be read right now, so nothing was done. Retry, after the `Retry-After` delay if the response gives one.

- `change_outcome_unknown` (HTTP status 503)

  Some of the request's changes may have been saved and others not. Send the same request again to finish it; changes already saved aren't repeated.

#### Example

```bash
curl https://api.anthropic.com/v1/organizations/workspaces/$WORKSPACE_ID \
    -H 'Content-Type: application/json' \
    -H 'anthropic-version: 2026-10-21' \
    -H "Authorization: Bearer $ANTHROPIC_API_KEY" \
    -d '{
          "display_color": "#6C5BB9",
          "external_key_id": "ekey_01SDCCSbTxrXDpWc1phhtcfK",
          "name": "Workspace Name",
          "tags": {
            "env": "prod",
            "team": "platform"
          },
          "user_profile_id": "uprof_01SDCCSbTxrXDpWc1phhtcfK"
        }'
```

##### Response (200)

```json
{
  "id": "wrkspc_01AbCdEfGhJkLmNpQrStUvWx",
  "archived_at": "2024-11-01T23:59:27.427722Z",
  "compartment_id": "f8a7b6c5-4d3e-4f1a-8b9c-0d1e2f3a4b5c",
  "created_at": "2024-10-30T23:58:27.427722Z",
  "data_residency": {
    "allowed_inference_geos": "unrestricted",
    "default_inference_geo": "global",
    "workspace_geo": "us"
  },
  "display_color": "#6C5BB9",
  "external_key_id": "ekey_01SDCCSbTxrXDpWc1phhtcfK",
  "name": "Workspace Name",
  "tags": {
    "env": "prod",
    "team": "platform"
  },
  "type": "workspace",
  "user_profile_id": "uprof_01SDCCSbTxrXDpWc1phhtcfK",
  "inference_data_privacy": {
    "human_review": {
      "type": "disabled"
    },
    "safeguards_storage": {
      "type": "internal"
    },
    "transcripts_storage": {
      "type": "internal"
    }
  }
}
```

#### Example (Claude Platform on AWS)

```bash
curl https://aws-external-anthropic.$AWS_REGION.api.aws/v1/organizations/workspaces/$WORKSPACE_ID \
    -H 'Content-Type: application/json' \
    -H 'anthropic-version: 2026-10-21' \
    --aws-sigv4 "aws:amz:$AWS_REGION:aws-external-anthropic" \
    --user "$AWS_ACCESS_KEY_ID:$AWS_SECRET_ACCESS_KEY" \
    -H "x-amz-security-token: $AWS_SESSION_TOKEN" \
    -H "anthropic-workspace-id: $ANTHROPIC_AWS_WORKSPACE_ID" \
    -d '{
          "display_color": "#6C5BB9",
          "external_key_id": "ekey_01SDCCSbTxrXDpWc1phhtcfK",
          "name": "Workspace Name",
          "tags": {
            "env": "prod",
            "team": "platform"
          },
          "user_profile_id": "uprof_01SDCCSbTxrXDpWc1phhtcfK"
        }'
```

#### Example (Google Cloud, Anthropic managed)

```bash
curl https://claude.googleapis.com/v1/projects/$ANTHROPIC_GOOGLE_CLOUD_PROJECT/locations/global/claudeOrganization/invoke/v1/organizations/workspaces/$WORKSPACE_ID \
    -H 'Content-Type: application/json' \
    -H 'anthropic-version: 2026-10-21' \
    -H "Authorization: Bearer $(gcloud auth application-default print-access-token)" \
    -d '{
          "display_color": "#6C5BB9",
          "external_key_id": "ekey_01SDCCSbTxrXDpWc1phhtcfK",
          "name": "Workspace Name",
          "tags": {
            "env": "prod",
            "team": "platform"
          },
          "user_profile_id": "uprof_01SDCCSbTxrXDpWc1phhtcfK"
        }'
```

### Archive Workspace

**POST** `/v1/organizations/workspaces/{workspace_id}/archive`

Archive Workspace

#### Path parameters

- `workspace_id: string`

#### Headers

- `"anthropic-version": optional string`

  The version of the Claude API you want to use.

  Read more about versioning and our version history [here](https://platform.claude.com/docs/en/api/versioning?sdk=http).

- `"anthropic-beta": optional array of AnthropicBeta`

  Optional. Send `efs-2026-10-01` in this header to use this endpoint's beta features: additional parameters, accepted values and response fields.

  - `string`

  - `"computer-use-2024-10-22"`

  - `"computer-use-2025-01-24"`

  - `"output-128k-2025-02-19"`

  - `"mcp-client-2025-04-04"`

  - `"mcp-client-2025-11-20"`

  - `"dev-full-thinking-2025-05-14"`

  - `"interleaved-thinking-2025-05-14"`

  - `"code-execution-2025-05-22"`

  - `"context-1m-2025-08-07"`

  - `"context-management-2025-06-27"`

  - `"model-context-window-exceeded-2025-08-26"`

  - `"fast-mode-2026-02-01"`

  - `"output-300k-2026-03-24"`

  - `"user-profiles-2026-03-24"`

  - `"user-profiles-2026-08-18"`

  - `"user-profiles-2026-09-04"`

  - `"advisor-tool-2026-03-01"`

  - `"managed-agents-2026-04-01"`

  - `"dreaming-2026-04-21"`

  - `"thinking-token-count-2026-05-13"`

  - `"server-side-fallback-2026-06-01"`

  - `"server-side-fallback-2026-07-01"`

  - `"fallback-credit-2026-06-01"`

  - `"fallback-credit-2026-07-01"`

  - `"agent-memory-2026-07-22"`

  - `"mid-conversation-tool-changes-2026-07-01"`

  - `"compact-2026-01-12"`

  - `"computer-use-2025-11-24"`

  - `"mcp-tunnels-2026-06-22"`

  - `"structured-outputs-2025-11-13"`

  - `"task-budgets-2026-03-13"`

  - `"thinking-display-updates-2026-08-18"`

  - `"mid-conversation-output-config-2026-07-01"`

  - `"thinking-binding-controls-2026-08-01"`

  - `"mid-conversation-system-clear-at-2026-08-21"`

  - `"compact-2026-09-04"`

  - `"inline-tools-2026-09-15"`

  - `"mcp-client-2026-09-15"`

  - `"ce-plugins-2026-09-01"`

  - `"spend-limit-reads-2026-09-26"`

  - `"telemetry-destinations-2026-08-11"`

  - `"webhooks-2026-10-07"`

  - `"admin-user-sign-out-2026-10-08"`

  - `"message-threads-2026-08-12"`

  - `"analytics-usage-cost-2026-08-24"`

  - `"experimental-claude-tag-2026-10-21"`

  - `"admin-ip-allowlist-2026-10-22"`

  - `"ce-claude-code-managed-settings-2026-10-06"`

  - `"ce-connectors-2026-09-16"`

  - `"ce-project-tags-2026-10-09"`

  - `"efs-2026-10-01"`

  - `"google-managed-data-controls-2026-09-01"`

  - `"mcp-client-2026-11-21"`

  - `"platform-efs-attestation-2026-11-05"`

  - `"resumption-2026-10-08"`

  - `"thinking-display-titles-2026-12-01"`

  - `"user-profiles-billing-2026-10-01"`

#### Returns

- `BetaWorkspace object`

  - `type: "workspace"`

    Object type.

    For Workspaces, this is always `"workspace"`.

    default: workspace

  - `id: string`

    ID of the Workspace.

  - `archived_at: string or null`

    RFC 3339 datetime string indicating when the Workspace was archived, or `null` if the Workspace is not archived.

    format: date-time

  - `compartment_id: string`

    Identifier for this Workspace's encryption compartment. When you configure an
    AWS KMS customer-managed encryption key (CMEK) that isn't bound to a user
    profile, reference this value in your KMS key-policy condition so the key is
    scoped to this compartment. On GCP and Azure, Anthropic enforces the compartment
    binding automatically; you do not need to reference this value in your key
    configuration. See the CMEK integration guide for the required key
    configuration; unless your organization is on Claude Platform on AWS, it
    includes a separate value used during key validation. On Claude Platform on AWS
    there is no separate validation value: your organization's own key is validated
    against this Workspace's own value when it is attached, so if its key policy
    uses the compartment condition, add this value to it before attaching the key.

  - `created_at: string`

    RFC 3339 datetime string indicating when the Workspace was created.

    format: date-time

  - `data_residency: BetaDataResidency`

    Data residency configuration.

    - `allowed_inference_geos: array of BetaAllowedInferenceGeo or "unrestricted"`

      Permitted inference geo values. 'unrestricted' means all geos are allowed.

      - `Geos = array of BetaAllowedInferenceGeo`

        - `"global"`

        - `"us"`

      - `"unrestricted"`

    - `default_inference_geo: "global" or "us"`

      Default inference geo applied when requests omit the parameter.

      - `"global"`

      - `"us"`

    - `workspace_geo: "us"`

      Geographic region for workspace data storage. Immutable after creation.

  - `display_color: string`

    Hex color code representing the Workspace in the Anthropic Console.

  - `external_key_id: string or null`

    ID of the customer-managed encryption key (CMEK) configuration to use for this
    Workspace. Setting this field requires CMEK to be enabled for your
    organization. When set, data stored for this Workspace is encrypted with the
    referenced key. Create key configurations with the External Keys API. On
    Claude Platform on AWS the value for an AWS KMS key is the key's ARN, and your
    organization's own key must be a single-Region key in the same Region as the
    Workspace. If that key is outside the Workspace's AWS account, it can be attached
    only by updating an active Workspace. On that platform the key is validated
    against this Workspace when it is attached, so a key-policy problem is reported
    as an error on this request. This field is write-once: once a key is attached to
    a Workspace it cannot be detached or replaced. To rotate key material, rotate
    the underlying key on your cloud KMS; the `external_key_id` stays the same.

  - `name: string`

    Name of the Workspace.

  - `tags: map[string]`

    User-defined tags as string key-value pairs. Keys may not begin with `anthropic`.

  - `user_profile_id: string or null`

    ID of the user profile attached to the Workspace, or null if it has none. Every inference request through a Workspace that has a user profile must name that profile.

  - `inference_data_privacy: optional BetaInferenceDataPrivacy`

    Where the Workspace's retained inference data and transcript copies go, and whether Anthropic's human review applies. The API returns this object only if you send `efs-2026-10-01` in the `anthropic-beta` header. The object includes `safeguards_storage` even if your organization doesn't have External Storage enabled. Each of the object's other fields appears only if the corresponding feature is enabled.

    - `human_review: optional BetaAnthropicHumanReview`

      The Workspace's human review setting. Human review is off only while this is `disabled` and Anthropic's approval stands.

      - `type: "disabled" or "enabled"`

        - `"disabled"`

        - `"enabled"`

    - `safeguards_storage: optional BetaStorageMember`

      Where the data Anthropic's safeguards systems retain for the Workspace goes. `external` sends it to the External Storage that `external_storage_id` names. `internal` means no External Storage: it goes to Anthropic's storage or, on a cloud provider's platform, to that provider's storage. `none` means that the organization's zero data retention applies, even if External Storage is still attached. A recent change may not have taken effect yet.

      - `BetaInternalStorage object`

        No External Storage for this purpose.

        - `type: "internal"`

          default: internal

      - `BetaExternalStorageMember object`

        The organization's External Storage that `external_storage_id` names.

        - `type: "external"`

          default: external

        - `external_storage_id: string`

          The External Storage ID, which starts with `estrg_`. Through Claude Platform on AWS, storage whose `provider_config.type` is `aws` has its bucket ARN as its ID instead: `arn:<partition>:s3:::<bucket_name>`, where `<partition>` is the partition of the bucket's region.

      - `BetaNoStorage object`

        The organization's zero data retention applies. For `safeguards_storage` only.

        - `type: "none"`

          default: none

    - `transcripts_storage: optional BetaStorageMember`

      Where copies of the Workspace's transcripts and its cases (Anthropic's safety findings about those transcripts) go. `external` sends them to the External Storage that `external_storage_id` names. `internal` means no External Storage, so no copies are made. A recent change may not have taken effect yet.

#### Errors

Any method can also return the general [HTTP errors](https://platform.claude.com/docs/en/api/errors?sdk=http).

Each code below is the value of `error.details.error_code` in the response body.

- `sandbox_egress_restricted` (HTTP status 403)

  The request came from a Claude sandbox with restricted network access, which is not allowed to make this request. Send it from outside the sandbox, or from a sandbox with unrestricted network access.

- `storage_attached_during_archive` (HTTP status 409)

  The Workspace was archived, but External Storage was attached to it during the archive and is still attached. To detach it, archive the Workspace again as a caller with the `data-controls:external-storage:attach` permission.

#### Example

```bash
curl https://api.anthropic.com/v1/organizations/workspaces/$WORKSPACE_ID/archive \
    -X POST \
    -H 'Content-Length: 0' \
    -H 'anthropic-version: 2026-10-21' \
    -H "Authorization: Bearer $ANTHROPIC_API_KEY"
```

##### Response (200)

```json
{
  "id": "wrkspc_01AbCdEfGhJkLmNpQrStUvWx",
  "archived_at": "2024-11-01T23:59:27.427722Z",
  "compartment_id": "f8a7b6c5-4d3e-4f1a-8b9c-0d1e2f3a4b5c",
  "created_at": "2024-10-30T23:58:27.427722Z",
  "data_residency": {
    "allowed_inference_geos": "unrestricted",
    "default_inference_geo": "global",
    "workspace_geo": "us"
  },
  "display_color": "#6C5BB9",
  "external_key_id": "ekey_01SDCCSbTxrXDpWc1phhtcfK",
  "name": "Workspace Name",
  "tags": {
    "env": "prod",
    "team": "platform"
  },
  "type": "workspace",
  "user_profile_id": "uprof_01SDCCSbTxrXDpWc1phhtcfK",
  "inference_data_privacy": {
    "human_review": {
      "type": "disabled"
    },
    "safeguards_storage": {
      "type": "internal"
    },
    "transcripts_storage": {
      "type": "internal"
    }
  }
}
```

#### Example (Claude Platform on AWS)

```bash
curl https://aws-external-anthropic.$AWS_REGION.api.aws/v1/organizations/workspaces/$WORKSPACE_ID/archive \
    -X POST \
    -H 'anthropic-version: 2026-10-21' \
    --aws-sigv4 "aws:amz:$AWS_REGION:aws-external-anthropic" \
    --user "$AWS_ACCESS_KEY_ID:$AWS_SECRET_ACCESS_KEY" \
    -H "x-amz-security-token: $AWS_SESSION_TOKEN" \
    -H "anthropic-workspace-id: $ANTHROPIC_AWS_WORKSPACE_ID"
```

#### Example (Google Cloud, Anthropic managed)

```bash
curl https://claude.googleapis.com/v1/projects/$ANTHROPIC_GOOGLE_CLOUD_PROJECT/locations/global/claudeOrganization/invoke/v1/organizations/workspaces/$WORKSPACE_ID/archive \
    -X POST \
    -H 'Content-Length: 0' \
    -H 'anthropic-version: 2026-10-21' \
    -H "Authorization: Bearer $(gcloud auth application-default print-access-token)"
```

## Organization › Workspaces › Rate Limits

### List Workspace Rate Limits

**GET** `/v1/organizations/workspaces/{workspace_id}/rate_limits`

List a workspace's rate limits.

By default, returns only the groups and limiter types that have a
workspace-level override. With `include_inherited=true`, returns every
group with organization-level limits the workspace can see, listing for
each the values it inherits from the organization as well as its own
overrides. Each value's `source` says which it is.

When `limit` is omitted, every matching entry is returned in a single
page; when `limit` truncates the result, follow `next_page` to fetch
the remaining entries.

#### Path parameters

- `workspace_id: string`

  The ID of the workspace.

#### Query parameters

- `group_type: optional "batch" or "files" or "model_group" or 3 more`

  Filter by group type.

  - `"batch"`

  - `"files"`

  - `"model_group"`

  - `"skills"`

  - `"token_count"`

  - `"web_search"`

- `include_inherited: optional boolean`

  Also list the limiter values the workspace inherits from the organization, including groups with no workspace-level override.

  default: false

- `limit: optional number`

  Maximum number of items to return per page. Ranges from `1` to `1000`.

  When omitted, every remaining entry is returned in a single page and `next_page` is `null`.

  minimum: 1, maximum: 1000

- `page: optional string`

  Opaque cursor from a previous response's `next_page`.

#### Headers

- `"anthropic-version": optional string`

  The version of the Claude API you want to use.

  Read more about versioning and our version history [here](https://platform.claude.com/docs/en/api/versioning?sdk=http).

#### Returns

- `data: array of BetaWorkspaceRateLimit`

  Rate-limit entries for the workspace: one per group with at least one override, or, with `include_inherited` set to `true`, one per group the workspace can see that has organization-level limits.

  - `type: "workspace_rate_limit"`

    Object type. Always `workspace_rate_limit` for workspace rate-limit entries.

    default: workspace_rate_limit

  - `group: BetaOrganizationRateLimitModelGroup or BetaOrganizationRateLimitBatchGroup or BetaOrganizationRateLimitTokenCountGroup or 3 more`

    The rate-limit group this entry's limits apply to.

    - `BetaOrganizationRateLimitModelGroup object`

      - `type: "model_group"`

        Always `model_group`: a family of models.

        default: model_group

      - `id: string`

        Opaque identifier of the rate-limit group (for example, `rlg_01VPTCmyiu5ZLsWkcxYG2pY8`). It is the same in every organization and never changes, unlike the entry's own identifier, which differs per organization.

      - `display_name: string`

        Human-readable name of the model group (for example, `Claude Sonnet 4.x`). For display only; it may change.

    - `BetaOrganizationRateLimitBatchGroup object`

      - `type: "batch"`

        Always `batch`: the Message Batches API.

        default: batch

      - `id: string`

        Opaque identifier of the rate-limit group (for example, `rlg_01VPTCmyiu5ZLsWkcxYG2pY8`). It is the same in every organization and never changes, unlike the entry's own identifier, which differs per organization.

    - `BetaOrganizationRateLimitTokenCountGroup object`

      - `type: "token_count"`

        Always `token_count`: the Token Count API.

        default: token_count

      - `id: string`

        Opaque identifier of the rate-limit group (for example, `rlg_01VPTCmyiu5ZLsWkcxYG2pY8`). It is the same in every organization and never changes, unlike the entry's own identifier, which differs per organization.

    - `BetaOrganizationRateLimitFilesGroup object`

      - `type: "files"`

        Always `files`: the Files API.

        default: files

      - `id: string`

        Opaque identifier of the rate-limit group (for example, `rlg_01VPTCmyiu5ZLsWkcxYG2pY8`). It is the same in every organization and never changes, unlike the entry's own identifier, which differs per organization.

    - `BetaOrganizationRateLimitSkillsGroup object`

      - `type: "skills"`

        Always `skills`: the Skills API.

        default: skills

      - `id: string`

        Opaque identifier of the rate-limit group (for example, `rlg_01VPTCmyiu5ZLsWkcxYG2pY8`). It is the same in every organization and never changes, unlike the entry's own identifier, which differs per organization.

    - `BetaOrganizationRateLimitWebSearchGroup object`

      - `type: "web_search"`

        Always `web_search`: the Messages API web search tool.

        default: web_search

      - `id: string`

        Opaque identifier of the rate-limit group (for example, `rlg_01VPTCmyiu5ZLsWkcxYG2pY8`). It is the same in every organization and never changes, unlike the entry's own identifier, which differs per organization.

  - `limits: array of BetaWorkspaceRateLimitValue`

    The workspace's limiter values for this group. By default only the limiter types with a workspace-level override are listed. With `include_inherited` set to `true`, the limiter types the workspace inherits from the organization are listed too, each marked by `source`.

    - `type: string`

      The limiter type (for example, `requests_per_minute` or `input_tokens_per_minute_cache_aware`).

    - `org_limit: number or null`

      The organization-level value for the same limiter type, for reference. `null` when the organization has no limit configured for this limiter type.

    - `source: BetaWorkspaceRateLimitWorkspaceSource or BetaWorkspaceRateLimitOrganizationSource`

      Where `value` comes from. `organization` values are listed only when `include_inherited` is `true`, and then `value` equals `org_limit`.

      - `BetaWorkspaceRateLimitWorkspaceSource object`

        - `type: "workspace"`

          Always `workspace`: a workspace-level override is stored.

          default: workspace

      - `BetaWorkspaceRateLimitOrganizationSource object`

        - `type: "organization"`

          Always `organization`: no workspace-level override is stored, so the organization's value applies.

          default: organization

    - `value: number`

      The workspace's value for this limiter type: the workspace-level override when `source.type` is `workspace`, otherwise the organization's value.

  - `models: array of string or null`

    Model names this entry's limits apply to, including aliases. `null` when `group.type` is not `"model_group"`. The list covers the models this workspace has access to, so it can differ between workspaces.

  - `rate_limit_id: string`

    The `id` of the organization's RateLimit entry this entry applies to.

  - `workspace_id: string`

    ID of the Workspace this entry applies to.

- `next_page: string or null`

  Opaque cursor for the next page of results, or `null` when no entries remain beyond this response.

#### Example

```bash
curl https://api.anthropic.com/v1/organizations/workspaces/$WORKSPACE_ID/rate_limits \
    -H 'anthropic-version: 2026-10-21' \
    -H "Authorization: Bearer $ANTHROPIC_API_KEY"
```

##### Response (200)

```json
{
  "data": [
    {
      "group": {
        "id": "id",
        "display_name": "display_name",
        "type": "model_group"
      },
      "limits": [
        {
          "org_limit": 0,
          "source": {
            "type": "workspace"
          },
          "type": "type",
          "value": 0
        }
      ],
      "models": [
        "string"
      ],
      "rate_limit_id": "rate_limit_id",
      "type": "workspace_rate_limit",
      "workspace_id": "workspace_id"
    }
  ],
  "next_page": "next_page"
}
```

#### Example (Claude Platform on AWS)

```bash
curl https://aws-external-anthropic.$AWS_REGION.api.aws/v1/organizations/workspaces/$WORKSPACE_ID/rate_limits \
    -H 'anthropic-version: 2026-10-21' \
    --aws-sigv4 "aws:amz:$AWS_REGION:aws-external-anthropic" \
    --user "$AWS_ACCESS_KEY_ID:$AWS_SECRET_ACCESS_KEY" \
    -H "x-amz-security-token: $AWS_SESSION_TOKEN" \
    -H "anthropic-workspace-id: $ANTHROPIC_AWS_WORKSPACE_ID"
```

#### Example (Google Cloud, Anthropic managed)

```bash
curl https://claude.googleapis.com/v1/projects/$ANTHROPIC_GOOGLE_CLOUD_PROJECT/locations/global/claudeOrganization/invoke/v1/organizations/workspaces/$WORKSPACE_ID/rate_limits \
    -H 'anthropic-version: 2026-10-21' \
    -H "Authorization: Bearer $(gcloud auth application-default print-access-token)"
```

### Set Workspace Rate Limits

**POST** `/v1/organizations/workspaces/{workspace_id}/rate_limits/{rate_limit_id}`

Set or clear rate-limit overrides for one rate-limit group in a workspace.

Only the limiter types named in `limits` change: an integer `value` sets
that type's override and `null` clears it. Types not named keep their
current value. A value above the organization's own limit is stored, but
the organization limit still applies, so the lower of the two is
enforced.

Returns the targeted group's entry with this request applied, in the shape
`GET /v1/organizations/workspaces/{workspace_id}/rate_limits` returns.
Changes take effect within about an hour.

#### Path parameters

- `workspace_id: string`

  The ID of the workspace.

- `rate_limit_id: string`

  The `id` of the organization's rate-limit entry to set overrides for.

#### Headers

- `"anthropic-version": optional string`

  The version of the Claude API you want to use.

  Read more about versioning and our version history [here](https://platform.claude.com/docs/en/api/versioning?sdk=http).

#### Body parameters

- `limits: array of BetaWorkspaceRateLimitUpdateValue`

  Limits to set or clear. Unspecified limit types are unchanged.

  minItems: 1, maxItems: 16

  - `type: BetaWorkspaceRateLimitType`

    Rate limiter type. `input_tokens_per_minute` counts every input token, cache reads included. `input_tokens_per_minute_cache_aware` does not count cache reads, and on current models the organization's input-token limit usually has this type. A workspace limit of either type applies alongside the organization's limit, not in place of it. Because cache reads count toward an `input_tokens_per_minute` limit, it can reject requests that read mostly from the cache while the organization's limit still has room.

    - `"fast_itpmca"`

    - `"fast_otpm"`

    - `"input_tokens_per_minute"`

    - `"input_tokens_per_minute_cache_aware"`

    - `"output_tokens_per_minute"`

    - `"requests_per_minute"`

    - `"tokens_per_day"`

    - `"tokens_per_minute"`

    - `"tool_uses_per_second"`

  - `value: number or null`

    New limit value. Set to null to clear the workspace override and fall back to the organization limit.

    minimum: 0, maximum: 9007199254740991

#### Returns

- `BetaWorkspaceRateLimit object`

  - `type: "workspace_rate_limit"`

    Object type. Always `workspace_rate_limit` for workspace rate-limit entries.

    default: workspace_rate_limit

  - `group: BetaOrganizationRateLimitModelGroup or BetaOrganizationRateLimitBatchGroup or BetaOrganizationRateLimitTokenCountGroup or 3 more`

    The rate-limit group this entry's limits apply to.

    - `BetaOrganizationRateLimitModelGroup object`

      - `type: "model_group"`

        Always `model_group`: a family of models.

        default: model_group

      - `id: string`

        Opaque identifier of the rate-limit group (for example, `rlg_01VPTCmyiu5ZLsWkcxYG2pY8`). It is the same in every organization and never changes, unlike the entry's own identifier, which differs per organization.

      - `display_name: string`

        Human-readable name of the model group (for example, `Claude Sonnet 4.x`). For display only; it may change.

    - `BetaOrganizationRateLimitBatchGroup object`

      - `type: "batch"`

        Always `batch`: the Message Batches API.

        default: batch

      - `id: string`

        Opaque identifier of the rate-limit group (for example, `rlg_01VPTCmyiu5ZLsWkcxYG2pY8`). It is the same in every organization and never changes, unlike the entry's own identifier, which differs per organization.

    - `BetaOrganizationRateLimitTokenCountGroup object`

      - `type: "token_count"`

        Always `token_count`: the Token Count API.

        default: token_count

      - `id: string`

        Opaque identifier of the rate-limit group (for example, `rlg_01VPTCmyiu5ZLsWkcxYG2pY8`). It is the same in every organization and never changes, unlike the entry's own identifier, which differs per organization.

    - `BetaOrganizationRateLimitFilesGroup object`

      - `type: "files"`

        Always `files`: the Files API.

        default: files

      - `id: string`

        Opaque identifier of the rate-limit group (for example, `rlg_01VPTCmyiu5ZLsWkcxYG2pY8`). It is the same in every organization and never changes, unlike the entry's own identifier, which differs per organization.

    - `BetaOrganizationRateLimitSkillsGroup object`

      - `type: "skills"`

        Always `skills`: the Skills API.

        default: skills

      - `id: string`

        Opaque identifier of the rate-limit group (for example, `rlg_01VPTCmyiu5ZLsWkcxYG2pY8`). It is the same in every organization and never changes, unlike the entry's own identifier, which differs per organization.

    - `BetaOrganizationRateLimitWebSearchGroup object`

      - `type: "web_search"`

        Always `web_search`: the Messages API web search tool.

        default: web_search

      - `id: string`

        Opaque identifier of the rate-limit group (for example, `rlg_01VPTCmyiu5ZLsWkcxYG2pY8`). It is the same in every organization and never changes, unlike the entry's own identifier, which differs per organization.

  - `limits: array of BetaWorkspaceRateLimitValue`

    The workspace's limiter values for this group. By default only the limiter types with a workspace-level override are listed. With `include_inherited` set to `true`, the limiter types the workspace inherits from the organization are listed too, each marked by `source`.

    - `type: string`

      The limiter type (for example, `requests_per_minute` or `input_tokens_per_minute_cache_aware`).

    - `org_limit: number or null`

      The organization-level value for the same limiter type, for reference. `null` when the organization has no limit configured for this limiter type.

    - `source: BetaWorkspaceRateLimitWorkspaceSource or BetaWorkspaceRateLimitOrganizationSource`

      Where `value` comes from. `organization` values are listed only when `include_inherited` is `true`, and then `value` equals `org_limit`.

      - `BetaWorkspaceRateLimitWorkspaceSource object`

        - `type: "workspace"`

          Always `workspace`: a workspace-level override is stored.

          default: workspace

      - `BetaWorkspaceRateLimitOrganizationSource object`

        - `type: "organization"`

          Always `organization`: no workspace-level override is stored, so the organization's value applies.

          default: organization

    - `value: number`

      The workspace's value for this limiter type: the workspace-level override when `source.type` is `workspace`, otherwise the organization's value.

  - `models: array of string or null`

    Model names this entry's limits apply to, including aliases. `null` when `group.type` is not `"model_group"`. The list covers the models this workspace has access to, so it can differ between workspaces.

  - `rate_limit_id: string`

    The `id` of the organization's RateLimit entry this entry applies to.

  - `workspace_id: string`

    ID of the Workspace this entry applies to.

#### Errors

Any method can also return the general [HTTP errors](https://platform.claude.com/docs/en/api/errors?sdk=http).

Each code below is the value of `error.details.error_code` in the response body.

- `sandbox_egress_restricted` (HTTP status 403)

  The request came from a Claude sandbox with restricted network access, which is not allowed to make this request. Send it from outside the sandbox, or from a sandbox with unrestricted network access.

#### Example

```bash
curl https://api.anthropic.com/v1/organizations/workspaces/$WORKSPACE_ID/rate_limits/$RATE_LIMIT_ID \
    -H 'Content-Type: application/json' \
    -H 'anthropic-version: 2026-10-21' \
    -H "Authorization: Bearer $ANTHROPIC_API_KEY" \
    -d '{
          "limits": [
            {
              "type": "fast_itpmca",
              "value": 0
            }
          ]
        }'
```

##### Response (200)

```json
{
  "group": {
    "id": "id",
    "display_name": "display_name",
    "type": "model_group"
  },
  "limits": [
    {
      "org_limit": 0,
      "source": {
        "type": "workspace"
      },
      "type": "type",
      "value": 0
    }
  ],
  "models": [
    "string"
  ],
  "rate_limit_id": "rate_limit_id",
  "type": "workspace_rate_limit",
  "workspace_id": "workspace_id"
}
```

#### Example (Claude Platform on AWS)

```bash
curl https://aws-external-anthropic.$AWS_REGION.api.aws/v1/organizations/workspaces/$WORKSPACE_ID/rate_limits/$RATE_LIMIT_ID \
    -H 'Content-Type: application/json' \
    -H 'anthropic-version: 2026-10-21' \
    --aws-sigv4 "aws:amz:$AWS_REGION:aws-external-anthropic" \
    --user "$AWS_ACCESS_KEY_ID:$AWS_SECRET_ACCESS_KEY" \
    -H "x-amz-security-token: $AWS_SESSION_TOKEN" \
    -H "anthropic-workspace-id: $ANTHROPIC_AWS_WORKSPACE_ID" \
    -d '{
          "limits": [
            {
              "type": "fast_itpmca",
              "value": 0
            }
          ]
        }'
```

## Organization › Workspaces › Members

### List Workspace Members

**GET** `/v1/organizations/workspaces/{workspace_id}/members`

List Workspace Members

#### Path parameters

- `workspace_id: string`

  ID of the Workspace.

#### Query parameters

- `after_id: optional string`

  ID of the object to use as a cursor for pagination. When provided, returns the page of results immediately after this object.

- `before_id: optional string`

  ID of the object to use as a cursor for pagination. When provided, returns the page of results immediately before this object.

- `limit: optional number`

  Number of items to return per page.

  Defaults to `20`. Ranges from `1` to `1000`.

  default: 20, minimum: 1, maximum: 1000

#### Headers

- `"anthropic-version": optional string`

  The version of the Claude API you want to use.

  Read more about versioning and our version history [here](https://platform.claude.com/docs/en/api/versioning?sdk=http).

#### Returns

- `data: array of BetaWorkspaceMember`

  - `type: "workspace_member"`

    Object type.

    For Workspace Members, this is always `"workspace_member"`.

    default: workspace_member

  - `user_id: string`

    ID of the User.

  - `workspace_id: string`

    ID of the Workspace.

  - `workspace_role: BetaWorkspaceRole`

    Role of the Workspace Member.

    - `"workspace_admin"`

    - `"workspace_billing"`

    - `"workspace_developer"`

    - `"workspace_restricted_developer"`

    - `"workspace_user"`

- `first_id: string or null`

  First ID in the `data` list. Can be used as the `before_id` for the previous page.

- `has_more: boolean`

  Indicates if there are more results in the requested page direction.

- `last_id: string or null`

  Last ID in the `data` list. Can be used as the `after_id` for the next page.

#### Example

```bash
curl https://api.anthropic.com/v1/organizations/workspaces/$WORKSPACE_ID/members \
    -H 'anthropic-version: 2026-10-21' \
    -H "Authorization: Bearer $ANTHROPIC_API_KEY"
```

##### Response (200)

```json
{
  "data": [
    {
      "type": "workspace_member",
      "user_id": "user_01WxYzAbCdEfGhJkMnPqRsTu",
      "workspace_id": "wrkspc_01AbCdEfGhJkLmNpQrStUvWx",
      "workspace_role": "workspace_admin"
    }
  ],
  "first_id": "first_id",
  "has_more": true,
  "last_id": "last_id"
}
```

### Create Workspace Member

**POST** `/v1/organizations/workspaces/{workspace_id}/members`

Create Workspace Member

#### Path parameters

- `workspace_id: string`

  ID of the Workspace.

#### Headers

- `"anthropic-version": optional string`

  The version of the Claude API you want to use.

  Read more about versioning and our version history [here](https://platform.claude.com/docs/en/api/versioning?sdk=http).

#### Body parameters

- `user_id: string`

  ID of the User.

- `workspace_role: BetaNoBillingWorkspaceRole`

  Role of the new Workspace Member. Cannot be `workspace_billing`.

  - `"workspace_admin"`

  - `"workspace_developer"`

  - `"workspace_restricted_developer"`

  - `"workspace_user"`

#### Returns

- `BetaWorkspaceMember object`

  - `type: "workspace_member"`

    Object type.

    For Workspace Members, this is always `"workspace_member"`.

    default: workspace_member

  - `user_id: string`

    ID of the User.

  - `workspace_id: string`

    ID of the Workspace.

  - `workspace_role: BetaWorkspaceRole`

    Role of the Workspace Member.

    - `"workspace_admin"`

    - `"workspace_billing"`

    - `"workspace_developer"`

    - `"workspace_restricted_developer"`

    - `"workspace_user"`

#### Errors

Any method can also return the general [HTTP errors](https://platform.claude.com/docs/en/api/errors?sdk=http).

Each code below is the value of `error.details.error_code` in the response body.

- `workspace_member_limit_exceeded` (HTTP status 400)

  The workspace has reached the member limit that Anthropic set for it.

- `sandbox_egress_restricted` (HTTP status 403)

  The request came from a Claude sandbox with restricted network access, which is not allowed to make this request. Send it from outside the sandbox, or from a sandbox with unrestricted network access.

#### Example

```bash
curl https://api.anthropic.com/v1/organizations/workspaces/$WORKSPACE_ID/members \
    -H 'Content-Type: application/json' \
    -H 'anthropic-version: 2026-10-21' \
    -H "Authorization: Bearer $ANTHROPIC_API_KEY" \
    -d '{
          "user_id": "user_01WxYzAbCdEfGhJkMnPqRsTu",
          "workspace_role": "workspace_admin"
        }'
```

##### Response (200)

```json
{
  "type": "workspace_member",
  "user_id": "user_01WxYzAbCdEfGhJkMnPqRsTu",
  "workspace_id": "wrkspc_01AbCdEfGhJkLmNpQrStUvWx",
  "workspace_role": "workspace_admin"
}
```

### Get Workspace Member

**GET** `/v1/organizations/workspaces/{workspace_id}/members/{user_id}`

Get Workspace Member

#### Path parameters

- `workspace_id: string`

  ID of the Workspace.

- `user_id: string`

  ID of the User.

#### Headers

- `"anthropic-version": optional string`

  The version of the Claude API you want to use.

  Read more about versioning and our version history [here](https://platform.claude.com/docs/en/api/versioning?sdk=http).

#### Returns

- `BetaWorkspaceMember object`

  - `type: "workspace_member"`

    Object type.

    For Workspace Members, this is always `"workspace_member"`.

    default: workspace_member

  - `user_id: string`

    ID of the User.

  - `workspace_id: string`

    ID of the Workspace.

  - `workspace_role: BetaWorkspaceRole`

    Role of the Workspace Member.

    - `"workspace_admin"`

    - `"workspace_billing"`

    - `"workspace_developer"`

    - `"workspace_restricted_developer"`

    - `"workspace_user"`

#### Example

```bash
curl https://api.anthropic.com/v1/organizations/workspaces/$WORKSPACE_ID/members/$USER_ID \
    -H 'anthropic-version: 2026-10-21' \
    -H "Authorization: Bearer $ANTHROPIC_API_KEY"
```

##### Response (200)

```json
{
  "type": "workspace_member",
  "user_id": "user_01WxYzAbCdEfGhJkMnPqRsTu",
  "workspace_id": "wrkspc_01AbCdEfGhJkLmNpQrStUvWx",
  "workspace_role": "workspace_admin"
}
```

### Update Workspace Member

**POST** `/v1/organizations/workspaces/{workspace_id}/members/{user_id}`

Update Workspace Member

#### Path parameters

- `workspace_id: string`

  ID of the Workspace.

- `user_id: string`

  ID of the User.

#### Headers

- `"anthropic-version": optional string`

  The version of the Claude API you want to use.

  Read more about versioning and our version history [here](https://platform.claude.com/docs/en/api/versioning?sdk=http).

#### Body parameters

- `workspace_role: BetaWorkspaceRole`

  New workspace role for the User.

  - `"workspace_admin"`

  - `"workspace_billing"`

  - `"workspace_developer"`

  - `"workspace_restricted_developer"`

  - `"workspace_user"`

#### Returns

- `BetaWorkspaceMember object`

  - `type: "workspace_member"`

    Object type.

    For Workspace Members, this is always `"workspace_member"`.

    default: workspace_member

  - `user_id: string`

    ID of the User.

  - `workspace_id: string`

    ID of the Workspace.

  - `workspace_role: BetaWorkspaceRole`

    Role of the Workspace Member.

    - `"workspace_admin"`

    - `"workspace_billing"`

    - `"workspace_developer"`

    - `"workspace_restricted_developer"`

    - `"workspace_user"`

#### Errors

Any method can also return the general [HTTP errors](https://platform.claude.com/docs/en/api/errors?sdk=http).

Each code below is the value of `error.details.error_code` in the response body.

- `workspace_member_limit_exceeded` (HTTP status 400)

  The workspace has reached the member limit that Anthropic set for it.

- `sandbox_egress_restricted` (HTTP status 403)

  The request came from a Claude sandbox with restricted network access, which is not allowed to make this request. Send it from outside the sandbox, or from a sandbox with unrestricted network access.

#### Example

```bash
curl https://api.anthropic.com/v1/organizations/workspaces/$WORKSPACE_ID/members/$USER_ID \
    -H 'Content-Type: application/json' \
    -H 'anthropic-version: 2026-10-21' \
    -H "Authorization: Bearer $ANTHROPIC_API_KEY" \
    -d '{
          "workspace_role": "workspace_admin"
        }'
```

##### Response (200)

```json
{
  "type": "workspace_member",
  "user_id": "user_01WxYzAbCdEfGhJkMnPqRsTu",
  "workspace_id": "wrkspc_01AbCdEfGhJkLmNpQrStUvWx",
  "workspace_role": "workspace_admin"
}
```

### Delete Workspace Member

**DELETE** `/v1/organizations/workspaces/{workspace_id}/members/{user_id}`

Delete Workspace Member

#### Path parameters

- `workspace_id: string`

  ID of the Workspace.

- `user_id: string`

  ID of the User.

#### Headers

- `"anthropic-version": optional string`

  The version of the Claude API you want to use.

  Read more about versioning and our version history [here](https://platform.claude.com/docs/en/api/versioning?sdk=http).

#### Returns

- `type: "workspace_member_deleted"`

  Deleted object type.

  For Workspace Members, this is always `"workspace_member_deleted"`.

  default: workspace_member_deleted

- `user_id: string`

  ID of the User.

- `workspace_id: string`

  ID of the Workspace.

#### Errors

Any method can also return the general [HTTP errors](https://platform.claude.com/docs/en/api/errors?sdk=http).

Each code below is the value of `error.details.error_code` in the response body.

- `sandbox_egress_restricted` (HTTP status 403)

  The request came from a Claude sandbox with restricted network access, which is not allowed to make this request. Send it from outside the sandbox, or from a sandbox with unrestricted network access.

#### Example

```bash
curl https://api.anthropic.com/v1/organizations/workspaces/$WORKSPACE_ID/members/$USER_ID \
    -X DELETE \
    -H 'anthropic-version: 2026-10-21' \
    -H "Authorization: Bearer $ANTHROPIC_API_KEY"
```

##### Response (200)

```json
{
  "type": "workspace_member_deleted",
  "user_id": "user_01WxYzAbCdEfGhJkMnPqRsTu",
  "workspace_id": "wrkspc_01AbCdEfGhJkLmNpQrStUvWx"
}
```

## Organization › Workspaces › Service Accounts

### List Service Account Workspace Members

**GET** `/v1/organizations/workspaces/{workspace_id}/service_accounts`

**Requires an OAuth access token with the `org:admin` scope**, from `ant auth login --scope org:admin` or a workload identity federation rule; Admin API keys are not accepted. See [Manage WIF with the Admin API](https://platform.claude.com/docs/en/manage-claude/wif-admin-api?sdk=http).

List the service accounts that are members of a workspace.

Each entry includes the service account's `workspace_role`. Use `limit`
and the `next_page` cursor to paginate. Archived workspaces return 400;
use `GET /service_accounts/{id}/workspaces` to audit memberships of an
archived workspace. The implicit default-workspace membership is not
included in this list. Memberships of archived service accounts are
omitted from the results.

#### Path parameters

- `workspace_id: string`

  ID of the workspace.

#### Query parameters

- `limit: optional number`

  Number of results per page.

  default: 20, minimum: 1, maximum: 100

- `page: optional string`

  Opaque cursor from a previous response's `next_page`.

#### Headers

- `"anthropic-version": optional string`

  The version of the Claude API you want to use.

  Read more about versioning and our version history [here](https://platform.claude.com/docs/en/api/versioning?sdk=http).

- `"anthropic-beta": optional array of AnthropicBeta`

  Optional header to specify the beta version(s) you want to use.

  - `string`

  - `"computer-use-2024-10-22"`

  - `"computer-use-2025-01-24"`

  - `"output-128k-2025-02-19"`

  - `"mcp-client-2025-04-04"`

  - `"mcp-client-2025-11-20"`

  - `"dev-full-thinking-2025-05-14"`

  - `"interleaved-thinking-2025-05-14"`

  - `"code-execution-2025-05-22"`

  - `"context-1m-2025-08-07"`

  - `"context-management-2025-06-27"`

  - `"model-context-window-exceeded-2025-08-26"`

  - `"fast-mode-2026-02-01"`

  - `"output-300k-2026-03-24"`

  - `"user-profiles-2026-03-24"`

  - `"user-profiles-2026-08-18"`

  - `"user-profiles-2026-09-04"`

  - `"advisor-tool-2026-03-01"`

  - `"managed-agents-2026-04-01"`

  - `"dreaming-2026-04-21"`

  - `"thinking-token-count-2026-05-13"`

  - `"server-side-fallback-2026-06-01"`

  - `"server-side-fallback-2026-07-01"`

  - `"fallback-credit-2026-06-01"`

  - `"fallback-credit-2026-07-01"`

  - `"agent-memory-2026-07-22"`

  - `"mid-conversation-tool-changes-2026-07-01"`

  - `"compact-2026-01-12"`

  - `"computer-use-2025-11-24"`

  - `"mcp-tunnels-2026-06-22"`

  - `"structured-outputs-2025-11-13"`

  - `"task-budgets-2026-03-13"`

  - `"thinking-display-updates-2026-08-18"`

  - `"mid-conversation-output-config-2026-07-01"`

  - `"thinking-binding-controls-2026-08-01"`

  - `"mid-conversation-system-clear-at-2026-08-21"`

  - `"compact-2026-09-04"`

  - `"inline-tools-2026-09-15"`

  - `"mcp-client-2026-09-15"`

  - `"ce-plugins-2026-09-01"`

  - `"spend-limit-reads-2026-09-26"`

  - `"telemetry-destinations-2026-08-11"`

  - `"webhooks-2026-10-07"`

  - `"admin-user-sign-out-2026-10-08"`

  - `"message-threads-2026-08-12"`

  - `"analytics-usage-cost-2026-08-24"`

  - `"experimental-claude-tag-2026-10-21"`

  - `"admin-ip-allowlist-2026-10-22"`

  - `"ce-claude-code-managed-settings-2026-10-06"`

  - `"ce-connectors-2026-09-16"`

  - `"ce-project-tags-2026-10-09"`

  - `"efs-2026-10-01"`

  - `"google-managed-data-controls-2026-09-01"`

  - `"mcp-client-2026-11-21"`

  - `"platform-efs-attestation-2026-11-05"`

  - `"resumption-2026-10-08"`

  - `"thinking-display-titles-2026-12-01"`

  - `"user-profiles-billing-2026-10-01"`

#### Returns

- `data: array of BetaServiceAccountWorkspaceMember`

  - `type: "service_account_workspace_member"`

    default: service_account_workspace_member

  - `created_by_actor_id: string or null`

    Tagged ID (`user_...`/`svac_...`) of the actor who created this membership.

  - `implicit: boolean or null`

    True when this is the implicit default-workspace membership every service account has when no explicit membership exists. Implicit memberships have role `workspace_user` and cannot be removed.

  - `service_account_id: string`

    Tagged service account ID (`svac_...`).

  - `workspace_id: string`

    Tagged workspace ID (`wrkspc_...`).

  - `workspace_role: BetaWorkspaceRole`

    Role of the service account in this workspace. Service accounts cannot hold the `workspace_billing` role.

    - `"workspace_admin"`

    - `"workspace_billing"`

    - `"workspace_developer"`

    - `"workspace_restricted_developer"`

    - `"workspace_user"`

- `next_page: string or null`

  Opaque cursor for the next page, or null if no more results.

#### Example

```bash
curl https://api.anthropic.com/v1/organizations/workspaces/$WORKSPACE_ID/service_accounts \
    -H 'anthropic-version: 2026-10-21' \
    -H "Authorization: Bearer $ANTHROPIC_API_KEY"
```

##### Response (200)

```json
{
  "data": [
    {
      "created_by_actor_id": "created_by_actor_id",
      "implicit": true,
      "service_account_id": "service_account_id",
      "type": "service_account_workspace_member",
      "workspace_id": "workspace_id",
      "workspace_role": "workspace_admin"
    }
  ],
  "next_page": "next_page"
}
```

### Create Service Account Workspace Member

**POST** `/v1/organizations/workspaces/{workspace_id}/service_accounts`

**Requires an OAuth access token with the `org:admin` scope**, from `ant auth login --scope org:admin` or a workload identity federation rule; Admin API keys are not accepted. See [Manage WIF with the Admin API](https://platform.claude.com/docs/en/manage-claude/wif-admin-api?sdk=http).

Add a service account to a workspace with the given `workspace_role`.

The role determines what the service account can do in the workspace and
which workspace-scoped permissions it can be granted when authenticating
through federation. Every service account is already an implicit
`workspace_user` member of the default workspace; adding it explicitly
assigns a chosen role. If the service account is already an explicit
member of the workspace, its `workspace_role` is replaced with the
value supplied here. Archived workspaces return 400. Archived service
accounts cannot be added and are rejected.

#### Path parameters

- `workspace_id: string`

  ID of the workspace.

#### Headers

- `"anthropic-version": optional string`

  The version of the Claude API you want to use.

  Read more about versioning and our version history [here](https://platform.claude.com/docs/en/api/versioning?sdk=http).

- `"anthropic-beta": optional array of AnthropicBeta`

  Optional header to specify the beta version(s) you want to use.

  - `string`

  - `"computer-use-2024-10-22"`

  - `"computer-use-2025-01-24"`

  - `"output-128k-2025-02-19"`

  - `"mcp-client-2025-04-04"`

  - `"mcp-client-2025-11-20"`

  - `"dev-full-thinking-2025-05-14"`

  - `"interleaved-thinking-2025-05-14"`

  - `"code-execution-2025-05-22"`

  - `"context-1m-2025-08-07"`

  - `"context-management-2025-06-27"`

  - `"model-context-window-exceeded-2025-08-26"`

  - `"fast-mode-2026-02-01"`

  - `"output-300k-2026-03-24"`

  - `"user-profiles-2026-03-24"`

  - `"user-profiles-2026-08-18"`

  - `"user-profiles-2026-09-04"`

  - `"advisor-tool-2026-03-01"`

  - `"managed-agents-2026-04-01"`

  - `"dreaming-2026-04-21"`

  - `"thinking-token-count-2026-05-13"`

  - `"server-side-fallback-2026-06-01"`

  - `"server-side-fallback-2026-07-01"`

  - `"fallback-credit-2026-06-01"`

  - `"fallback-credit-2026-07-01"`

  - `"agent-memory-2026-07-22"`

  - `"mid-conversation-tool-changes-2026-07-01"`

  - `"compact-2026-01-12"`

  - `"computer-use-2025-11-24"`

  - `"mcp-tunnels-2026-06-22"`

  - `"structured-outputs-2025-11-13"`

  - `"task-budgets-2026-03-13"`

  - `"thinking-display-updates-2026-08-18"`

  - `"mid-conversation-output-config-2026-07-01"`

  - `"thinking-binding-controls-2026-08-01"`

  - `"mid-conversation-system-clear-at-2026-08-21"`

  - `"compact-2026-09-04"`

  - `"inline-tools-2026-09-15"`

  - `"mcp-client-2026-09-15"`

  - `"ce-plugins-2026-09-01"`

  - `"spend-limit-reads-2026-09-26"`

  - `"telemetry-destinations-2026-08-11"`

  - `"webhooks-2026-10-07"`

  - `"admin-user-sign-out-2026-10-08"`

  - `"message-threads-2026-08-12"`

  - `"analytics-usage-cost-2026-08-24"`

  - `"experimental-claude-tag-2026-10-21"`

  - `"admin-ip-allowlist-2026-10-22"`

  - `"ce-claude-code-managed-settings-2026-10-06"`

  - `"ce-connectors-2026-09-16"`

  - `"ce-project-tags-2026-10-09"`

  - `"efs-2026-10-01"`

  - `"google-managed-data-controls-2026-09-01"`

  - `"mcp-client-2026-11-21"`

  - `"platform-efs-attestation-2026-11-05"`

  - `"resumption-2026-10-08"`

  - `"thinking-display-titles-2026-12-01"`

  - `"user-profiles-billing-2026-10-01"`

#### Body parameters

- `service_account_id: string`

  Tagged service account ID to add.

- `workspace_role: BetaNoBillingWorkspaceRole`

  Role to assign to the service account in this workspace.

  - `"workspace_admin"`

  - `"workspace_developer"`

  - `"workspace_restricted_developer"`

  - `"workspace_user"`

#### Returns

- `BetaServiceAccountWorkspaceMember object`

  - `type: "service_account_workspace_member"`

    default: service_account_workspace_member

  - `created_by_actor_id: string or null`

    Tagged ID (`user_...`/`svac_...`) of the actor who created this membership.

  - `implicit: boolean or null`

    True when this is the implicit default-workspace membership every service account has when no explicit membership exists. Implicit memberships have role `workspace_user` and cannot be removed.

  - `service_account_id: string`

    Tagged service account ID (`svac_...`).

  - `workspace_id: string`

    Tagged workspace ID (`wrkspc_...`).

  - `workspace_role: BetaWorkspaceRole`

    Role of the service account in this workspace. Service accounts cannot hold the `workspace_billing` role.

    - `"workspace_admin"`

    - `"workspace_billing"`

    - `"workspace_developer"`

    - `"workspace_restricted_developer"`

    - `"workspace_user"`

#### Errors

Any method can also return the general [HTTP errors](https://platform.claude.com/docs/en/api/errors?sdk=http).

Each code below is the value of `error.details.error_code` in the response body.

- `sandbox_egress_restricted` (HTTP status 403)

  The request came from a Claude sandbox with restricted network access, which is not allowed to make this request. Send it from outside the sandbox, or from a sandbox with unrestricted network access.

#### Example

```bash
curl https://api.anthropic.com/v1/organizations/workspaces/$WORKSPACE_ID/service_accounts \
    -H 'Content-Type: application/json' \
    -H 'anthropic-version: 2026-10-21' \
    -H "Authorization: Bearer $ANTHROPIC_API_KEY" \
    -d '{
          "service_account_id": "svac_01SDCCSbTxrXDpWc1phhtcfK",
          "workspace_role": "workspace_admin"
        }'
```

##### Response (200)

```json
{
  "created_by_actor_id": "created_by_actor_id",
  "implicit": true,
  "service_account_id": "service_account_id",
  "type": "service_account_workspace_member",
  "workspace_id": "workspace_id",
  "workspace_role": "workspace_admin"
}
```

### Get Service Account Workspace Member

**GET** `/v1/organizations/workspaces/{workspace_id}/service_accounts/{service_account_id}`

**Requires an OAuth access token with the `org:admin` scope**, from `ant auth login --scope org:admin` or a workload identity federation rule; Admin API keys are not accepted. See [Manage WIF with the Admin API](https://platform.claude.com/docs/en/manage-claude/wif-admin-api?sdk=http).

Retrieve a service account's membership in a workspace.

Returns the membership record, including the service account's
`workspace_role` in this workspace. Archived workspaces return 400. For
the default workspace, returns the implicit (`implicit: true`)
membership when no explicit membership exists; an explicitly added
membership is returned with its assigned role. An archived service
account returns 404.

#### Path parameters

- `workspace_id: string`

  ID of the workspace.

- `service_account_id: string`

  ID of the service account.

#### Headers

- `"anthropic-version": optional string`

  The version of the Claude API you want to use.

  Read more about versioning and our version history [here](https://platform.claude.com/docs/en/api/versioning?sdk=http).

- `"anthropic-beta": optional array of AnthropicBeta`

  Optional header to specify the beta version(s) you want to use.

  - `string`

  - `"computer-use-2024-10-22"`

  - `"computer-use-2025-01-24"`

  - `"output-128k-2025-02-19"`

  - `"mcp-client-2025-04-04"`

  - `"mcp-client-2025-11-20"`

  - `"dev-full-thinking-2025-05-14"`

  - `"interleaved-thinking-2025-05-14"`

  - `"code-execution-2025-05-22"`

  - `"context-1m-2025-08-07"`

  - `"context-management-2025-06-27"`

  - `"model-context-window-exceeded-2025-08-26"`

  - `"fast-mode-2026-02-01"`

  - `"output-300k-2026-03-24"`

  - `"user-profiles-2026-03-24"`

  - `"user-profiles-2026-08-18"`

  - `"user-profiles-2026-09-04"`

  - `"advisor-tool-2026-03-01"`

  - `"managed-agents-2026-04-01"`

  - `"dreaming-2026-04-21"`

  - `"thinking-token-count-2026-05-13"`

  - `"server-side-fallback-2026-06-01"`

  - `"server-side-fallback-2026-07-01"`

  - `"fallback-credit-2026-06-01"`

  - `"fallback-credit-2026-07-01"`

  - `"agent-memory-2026-07-22"`

  - `"mid-conversation-tool-changes-2026-07-01"`

  - `"compact-2026-01-12"`

  - `"computer-use-2025-11-24"`

  - `"mcp-tunnels-2026-06-22"`

  - `"structured-outputs-2025-11-13"`

  - `"task-budgets-2026-03-13"`

  - `"thinking-display-updates-2026-08-18"`

  - `"mid-conversation-output-config-2026-07-01"`

  - `"thinking-binding-controls-2026-08-01"`

  - `"mid-conversation-system-clear-at-2026-08-21"`

  - `"compact-2026-09-04"`

  - `"inline-tools-2026-09-15"`

  - `"mcp-client-2026-09-15"`

  - `"ce-plugins-2026-09-01"`

  - `"spend-limit-reads-2026-09-26"`

  - `"telemetry-destinations-2026-08-11"`

  - `"webhooks-2026-10-07"`

  - `"admin-user-sign-out-2026-10-08"`

  - `"message-threads-2026-08-12"`

  - `"analytics-usage-cost-2026-08-24"`

  - `"experimental-claude-tag-2026-10-21"`

  - `"admin-ip-allowlist-2026-10-22"`

  - `"ce-claude-code-managed-settings-2026-10-06"`

  - `"ce-connectors-2026-09-16"`

  - `"ce-project-tags-2026-10-09"`

  - `"efs-2026-10-01"`

  - `"google-managed-data-controls-2026-09-01"`

  - `"mcp-client-2026-11-21"`

  - `"platform-efs-attestation-2026-11-05"`

  - `"resumption-2026-10-08"`

  - `"thinking-display-titles-2026-12-01"`

  - `"user-profiles-billing-2026-10-01"`

#### Returns

- `BetaServiceAccountWorkspaceMember object`

  - `type: "service_account_workspace_member"`

    default: service_account_workspace_member

  - `created_by_actor_id: string or null`

    Tagged ID (`user_...`/`svac_...`) of the actor who created this membership.

  - `implicit: boolean or null`

    True when this is the implicit default-workspace membership every service account has when no explicit membership exists. Implicit memberships have role `workspace_user` and cannot be removed.

  - `service_account_id: string`

    Tagged service account ID (`svac_...`).

  - `workspace_id: string`

    Tagged workspace ID (`wrkspc_...`).

  - `workspace_role: BetaWorkspaceRole`

    Role of the service account in this workspace. Service accounts cannot hold the `workspace_billing` role.

    - `"workspace_admin"`

    - `"workspace_billing"`

    - `"workspace_developer"`

    - `"workspace_restricted_developer"`

    - `"workspace_user"`

#### Example

```bash
curl https://api.anthropic.com/v1/organizations/workspaces/$WORKSPACE_ID/service_accounts/$SERVICE_ACCOUNT_ID \
    -H 'anthropic-version: 2026-10-21' \
    -H "Authorization: Bearer $ANTHROPIC_API_KEY"
```

##### Response (200)

```json
{
  "created_by_actor_id": "created_by_actor_id",
  "implicit": true,
  "service_account_id": "service_account_id",
  "type": "service_account_workspace_member",
  "workspace_id": "workspace_id",
  "workspace_role": "workspace_admin"
}
```

### Update Service Account Workspace Member

**POST** `/v1/organizations/workspaces/{workspace_id}/service_accounts/{service_account_id}`

**Requires an OAuth access token with the `org:admin` scope**, from `ant auth login --scope org:admin` or a workload identity federation rule; Admin API keys are not accepted. See [Manage WIF with the Admin API](https://platform.claude.com/docs/en/manage-claude/wif-admin-api?sdk=http).

Change a service account's role in a workspace.

The new `workspace_role` replaces the current one. Only explicit
memberships can be updated; to set a role on the implicit
default-workspace membership, add the service account explicitly with
`POST /workspaces/{workspace_id}/service_accounts`. Archived workspaces
return 400. Archived service accounts cannot be updated and are
rejected.

#### Path parameters

- `workspace_id: string`

  ID of the workspace.

- `service_account_id: string`

  ID of the service account.

#### Headers

- `"anthropic-version": optional string`

  The version of the Claude API you want to use.

  Read more about versioning and our version history [here](https://platform.claude.com/docs/en/api/versioning?sdk=http).

- `"anthropic-beta": optional array of AnthropicBeta`

  Optional header to specify the beta version(s) you want to use.

  - `string`

  - `"computer-use-2024-10-22"`

  - `"computer-use-2025-01-24"`

  - `"output-128k-2025-02-19"`

  - `"mcp-client-2025-04-04"`

  - `"mcp-client-2025-11-20"`

  - `"dev-full-thinking-2025-05-14"`

  - `"interleaved-thinking-2025-05-14"`

  - `"code-execution-2025-05-22"`

  - `"context-1m-2025-08-07"`

  - `"context-management-2025-06-27"`

  - `"model-context-window-exceeded-2025-08-26"`

  - `"fast-mode-2026-02-01"`

  - `"output-300k-2026-03-24"`

  - `"user-profiles-2026-03-24"`

  - `"user-profiles-2026-08-18"`

  - `"user-profiles-2026-09-04"`

  - `"advisor-tool-2026-03-01"`

  - `"managed-agents-2026-04-01"`

  - `"dreaming-2026-04-21"`

  - `"thinking-token-count-2026-05-13"`

  - `"server-side-fallback-2026-06-01"`

  - `"server-side-fallback-2026-07-01"`

  - `"fallback-credit-2026-06-01"`

  - `"fallback-credit-2026-07-01"`

  - `"agent-memory-2026-07-22"`

  - `"mid-conversation-tool-changes-2026-07-01"`

  - `"compact-2026-01-12"`

  - `"computer-use-2025-11-24"`

  - `"mcp-tunnels-2026-06-22"`

  - `"structured-outputs-2025-11-13"`

  - `"task-budgets-2026-03-13"`

  - `"thinking-display-updates-2026-08-18"`

  - `"mid-conversation-output-config-2026-07-01"`

  - `"thinking-binding-controls-2026-08-01"`

  - `"mid-conversation-system-clear-at-2026-08-21"`

  - `"compact-2026-09-04"`

  - `"inline-tools-2026-09-15"`

  - `"mcp-client-2026-09-15"`

  - `"ce-plugins-2026-09-01"`

  - `"spend-limit-reads-2026-09-26"`

  - `"telemetry-destinations-2026-08-11"`

  - `"webhooks-2026-10-07"`

  - `"admin-user-sign-out-2026-10-08"`

  - `"message-threads-2026-08-12"`

  - `"analytics-usage-cost-2026-08-24"`

  - `"experimental-claude-tag-2026-10-21"`

  - `"admin-ip-allowlist-2026-10-22"`

  - `"ce-claude-code-managed-settings-2026-10-06"`

  - `"ce-connectors-2026-09-16"`

  - `"ce-project-tags-2026-10-09"`

  - `"efs-2026-10-01"`

  - `"google-managed-data-controls-2026-09-01"`

  - `"mcp-client-2026-11-21"`

  - `"platform-efs-attestation-2026-11-05"`

  - `"resumption-2026-10-08"`

  - `"thinking-display-titles-2026-12-01"`

  - `"user-profiles-billing-2026-10-01"`

#### Body parameters

- `workspace_role: BetaNoBillingWorkspaceRole`

  New role for the service account in this workspace.

  - `"workspace_admin"`

  - `"workspace_developer"`

  - `"workspace_restricted_developer"`

  - `"workspace_user"`

#### Returns

- `BetaServiceAccountWorkspaceMember object`

  - `type: "service_account_workspace_member"`

    default: service_account_workspace_member

  - `created_by_actor_id: string or null`

    Tagged ID (`user_...`/`svac_...`) of the actor who created this membership.

  - `implicit: boolean or null`

    True when this is the implicit default-workspace membership every service account has when no explicit membership exists. Implicit memberships have role `workspace_user` and cannot be removed.

  - `service_account_id: string`

    Tagged service account ID (`svac_...`).

  - `workspace_id: string`

    Tagged workspace ID (`wrkspc_...`).

  - `workspace_role: BetaWorkspaceRole`

    Role of the service account in this workspace. Service accounts cannot hold the `workspace_billing` role.

    - `"workspace_admin"`

    - `"workspace_billing"`

    - `"workspace_developer"`

    - `"workspace_restricted_developer"`

    - `"workspace_user"`

#### Errors

Any method can also return the general [HTTP errors](https://platform.claude.com/docs/en/api/errors?sdk=http).

Each code below is the value of `error.details.error_code` in the response body.

- `sandbox_egress_restricted` (HTTP status 403)

  The request came from a Claude sandbox with restricted network access, which is not allowed to make this request. Send it from outside the sandbox, or from a sandbox with unrestricted network access.

#### Example

```bash
curl https://api.anthropic.com/v1/organizations/workspaces/$WORKSPACE_ID/service_accounts/$SERVICE_ACCOUNT_ID \
    -H 'Content-Type: application/json' \
    -H 'anthropic-version: 2026-10-21' \
    -H "Authorization: Bearer $ANTHROPIC_API_KEY" \
    -d '{
          "workspace_role": "workspace_admin"
        }'
```

##### Response (200)

```json
{
  "created_by_actor_id": "created_by_actor_id",
  "implicit": true,
  "service_account_id": "service_account_id",
  "type": "service_account_workspace_member",
  "workspace_id": "workspace_id",
  "workspace_role": "workspace_admin"
}
```

### Delete Service Account Workspace Member

**DELETE** `/v1/organizations/workspaces/{workspace_id}/service_accounts/{service_account_id}`

**Requires an OAuth access token with the `org:admin` scope**, from `ant auth login --scope org:admin` or a workload identity federation rule; Admin API keys are not accepted. See [Manage WIF with the Admin API](https://platform.claude.com/docs/en/manage-claude/wif-admin-api?sdk=http).

Remove a service account from a workspace.

Removal is idempotent (returns 200 even if the membership was already
removed). A DELETE against the implicit default-workspace membership
returns 200 but is a no-op and the membership persists; deleting an
explicit default-workspace row reverts to the implicit `workspace_user`
membership. Archived workspaces return 400.

#### Path parameters

- `workspace_id: string`

  ID of the workspace.

- `service_account_id: string`

  ID of the service account.

#### Headers

- `"anthropic-version": optional string`

  The version of the Claude API you want to use.

  Read more about versioning and our version history [here](https://platform.claude.com/docs/en/api/versioning?sdk=http).

- `"anthropic-beta": optional array of AnthropicBeta`

  Optional header to specify the beta version(s) you want to use.

  - `string`

  - `"computer-use-2024-10-22"`

  - `"computer-use-2025-01-24"`

  - `"output-128k-2025-02-19"`

  - `"mcp-client-2025-04-04"`

  - `"mcp-client-2025-11-20"`

  - `"dev-full-thinking-2025-05-14"`

  - `"interleaved-thinking-2025-05-14"`

  - `"code-execution-2025-05-22"`

  - `"context-1m-2025-08-07"`

  - `"context-management-2025-06-27"`

  - `"model-context-window-exceeded-2025-08-26"`

  - `"fast-mode-2026-02-01"`

  - `"output-300k-2026-03-24"`

  - `"user-profiles-2026-03-24"`

  - `"user-profiles-2026-08-18"`

  - `"user-profiles-2026-09-04"`

  - `"advisor-tool-2026-03-01"`

  - `"managed-agents-2026-04-01"`

  - `"dreaming-2026-04-21"`

  - `"thinking-token-count-2026-05-13"`

  - `"server-side-fallback-2026-06-01"`

  - `"server-side-fallback-2026-07-01"`

  - `"fallback-credit-2026-06-01"`

  - `"fallback-credit-2026-07-01"`

  - `"agent-memory-2026-07-22"`

  - `"mid-conversation-tool-changes-2026-07-01"`

  - `"compact-2026-01-12"`

  - `"computer-use-2025-11-24"`

  - `"mcp-tunnels-2026-06-22"`

  - `"structured-outputs-2025-11-13"`

  - `"task-budgets-2026-03-13"`

  - `"thinking-display-updates-2026-08-18"`

  - `"mid-conversation-output-config-2026-07-01"`

  - `"thinking-binding-controls-2026-08-01"`

  - `"mid-conversation-system-clear-at-2026-08-21"`

  - `"compact-2026-09-04"`

  - `"inline-tools-2026-09-15"`

  - `"mcp-client-2026-09-15"`

  - `"ce-plugins-2026-09-01"`

  - `"spend-limit-reads-2026-09-26"`

  - `"telemetry-destinations-2026-08-11"`

  - `"webhooks-2026-10-07"`

  - `"admin-user-sign-out-2026-10-08"`

  - `"message-threads-2026-08-12"`

  - `"analytics-usage-cost-2026-08-24"`

  - `"experimental-claude-tag-2026-10-21"`

  - `"admin-ip-allowlist-2026-10-22"`

  - `"ce-claude-code-managed-settings-2026-10-06"`

  - `"ce-connectors-2026-09-16"`

  - `"ce-project-tags-2026-10-09"`

  - `"efs-2026-10-01"`

  - `"google-managed-data-controls-2026-09-01"`

  - `"mcp-client-2026-11-21"`

  - `"platform-efs-attestation-2026-11-05"`

  - `"resumption-2026-10-08"`

  - `"thinking-display-titles-2026-12-01"`

  - `"user-profiles-billing-2026-10-01"`

#### Returns

- `type: "service_account_workspace_member_deleted"`

  default: service_account_workspace_member_deleted

- `service_account_id: string`

  Tagged service account ID (`svac_...`) named in the delete request. Removal is idempotent; see the endpoint description for the implicit-membership no-op.

- `workspace_id: string`

  Tagged workspace ID (`wrkspc_...`) named in the delete request.

#### Errors

Any method can also return the general [HTTP errors](https://platform.claude.com/docs/en/api/errors?sdk=http).

Each code below is the value of `error.details.error_code` in the response body.

- `sandbox_egress_restricted` (HTTP status 403)

  The request came from a Claude sandbox with restricted network access, which is not allowed to make this request. Send it from outside the sandbox, or from a sandbox with unrestricted network access.

#### Example

```bash
curl https://api.anthropic.com/v1/organizations/workspaces/$WORKSPACE_ID/service_accounts/$SERVICE_ACCOUNT_ID \
    -X DELETE \
    -H 'anthropic-version: 2026-10-21' \
    -H "Authorization: Bearer $ANTHROPIC_API_KEY"
```

##### Response (200)

```json
{
  "service_account_id": "service_account_id",
  "type": "service_account_workspace_member_deleted",
  "workspace_id": "workspace_id"
}
```

## Organization › Rate Limits

### List Organization Rate Limits

**GET** `/v1/organizations/rate_limits`

List Messages API rate limits for your organization.

Each entry corresponds to one rate-limit group (either a model family
or an API-surface category such as the Message Batches API or the web
search tool) and contains the set of limiter values that apply to it.

When `limit` is omitted, every matching entry is returned in a single
page; when `limit` truncates the result, follow `next_page` to fetch
the remaining entries.

#### Query parameters

- `group_type: optional "batch" or "files" or "model_group" or 3 more`

  Filter by group type.

  - `"batch"`

  - `"files"`

  - `"model_group"`

  - `"skills"`

  - `"token_count"`

  - `"web_search"`

- `limit: optional number`

  Maximum number of items to return per page. Ranges from `1` to `1000`.

  When omitted, every remaining entry is returned in a single page and `next_page` is `null`.

  minimum: 1, maximum: 1000

- `model: optional string`

  Filter to the single entry containing this model. Accepts full model names and aliases. Returns 404 if the model is not found or has no rate limits for this organization.

- `page: optional string`

  Opaque cursor from a previous response's `next_page`.

#### Headers

- `"anthropic-version": optional string`

  The version of the Claude API you want to use.

  Read more about versioning and our version history [here](https://platform.claude.com/docs/en/api/versioning?sdk=http).

#### Returns

- `data: array of BetaOrganizationRateLimit`

  Rate-limit entries for the organization, one per group.

  - `type: "rate_limit"`

    Object type. Always `rate_limit` for organization rate-limit entries.

    default: rate_limit

  - `id: string`

    Identifier of this rate-limit entry. It is stable within the organization and differs between organizations; the group's own identifier is `group.id`. Pass it as `rate_limit_id` to set a workspace's overrides for this group.

  - `group: BetaOrganizationRateLimitModelGroup or BetaOrganizationRateLimitBatchGroup or BetaOrganizationRateLimitTokenCountGroup or 3 more`

    The rate-limit group this entry's limits apply to.

    - `BetaOrganizationRateLimitModelGroup object`

      - `type: "model_group"`

        Always `model_group`: a family of models.

        default: model_group

      - `id: string`

        Opaque identifier of the rate-limit group (for example, `rlg_01VPTCmyiu5ZLsWkcxYG2pY8`). It is the same in every organization and never changes, unlike the entry's own identifier, which differs per organization.

      - `display_name: string`

        Human-readable name of the model group (for example, `Claude Sonnet 4.x`). For display only; it may change.

    - `BetaOrganizationRateLimitBatchGroup object`

      - `type: "batch"`

        Always `batch`: the Message Batches API.

        default: batch

      - `id: string`

        Opaque identifier of the rate-limit group (for example, `rlg_01VPTCmyiu5ZLsWkcxYG2pY8`). It is the same in every organization and never changes, unlike the entry's own identifier, which differs per organization.

    - `BetaOrganizationRateLimitTokenCountGroup object`

      - `type: "token_count"`

        Always `token_count`: the Token Count API.

        default: token_count

      - `id: string`

        Opaque identifier of the rate-limit group (for example, `rlg_01VPTCmyiu5ZLsWkcxYG2pY8`). It is the same in every organization and never changes, unlike the entry's own identifier, which differs per organization.

    - `BetaOrganizationRateLimitFilesGroup object`

      - `type: "files"`

        Always `files`: the Files API.

        default: files

      - `id: string`

        Opaque identifier of the rate-limit group (for example, `rlg_01VPTCmyiu5ZLsWkcxYG2pY8`). It is the same in every organization and never changes, unlike the entry's own identifier, which differs per organization.

    - `BetaOrganizationRateLimitSkillsGroup object`

      - `type: "skills"`

        Always `skills`: the Skills API.

        default: skills

      - `id: string`

        Opaque identifier of the rate-limit group (for example, `rlg_01VPTCmyiu5ZLsWkcxYG2pY8`). It is the same in every organization and never changes, unlike the entry's own identifier, which differs per organization.

    - `BetaOrganizationRateLimitWebSearchGroup object`

      - `type: "web_search"`

        Always `web_search`: the Messages API web search tool.

        default: web_search

      - `id: string`

        Opaque identifier of the rate-limit group (for example, `rlg_01VPTCmyiu5ZLsWkcxYG2pY8`). It is the same in every organization and never changes, unlike the entry's own identifier, which differs per organization.

  - `limits: array of BetaOrganizationRateLimitValue`

    The limiter values that apply to this group.

    - `type: string`

      The limiter type (for example, `requests_per_minute` or `input_tokens_per_minute_cache_aware`).

    - `value: number`

      The configured limit value for this limiter type.

  - `models: array of string or null`

    Model names this entry's limits apply to, including aliases. `null` when `group.type` is not `"model_group"`. The list covers the models your organization has access to, so it can differ between organizations.

- `next_page: string or null`

  Opaque cursor for the next page of results, or `null` when no entries remain beyond this response.

#### Example

```bash
curl https://api.anthropic.com/v1/organizations/rate_limits \
    -H 'anthropic-version: 2026-10-21' \
    -H "Authorization: Bearer $ANTHROPIC_API_KEY"
```

##### Response (200)

```json
{
  "data": [
    {
      "id": "id",
      "group": {
        "id": "id",
        "display_name": "display_name",
        "type": "model_group"
      },
      "limits": [
        {
          "type": "type",
          "value": 0
        }
      ],
      "models": [
        "string"
      ],
      "type": "rate_limit"
    }
  ],
  "next_page": "next_page"
}
```

#### Example (Claude Platform on AWS)

```bash
curl https://aws-external-anthropic.$AWS_REGION.api.aws/v1/organizations/rate_limits \
    -H 'anthropic-version: 2026-10-21' \
    --aws-sigv4 "aws:amz:$AWS_REGION:aws-external-anthropic" \
    --user "$AWS_ACCESS_KEY_ID:$AWS_SECRET_ACCESS_KEY" \
    -H "x-amz-security-token: $AWS_SESSION_TOKEN" \
    -H "anthropic-workspace-id: $ANTHROPIC_AWS_WORKSPACE_ID"
```

#### Example (Google Cloud, Anthropic managed)

```bash
curl https://claude.googleapis.com/v1/projects/$ANTHROPIC_GOOGLE_CLOUD_PROJECT/locations/global/claudeOrganization/invoke/v1/organizations/rate_limits \
    -H 'anthropic-version: 2026-10-21' \
    -H "Authorization: Bearer $(gcloud auth application-default print-access-token)"
```

## Organization › Compliance Settings

### Get Compliance Settings

**GET** `/v1/organizations/compliance_settings`

Retrieve your organization's Compliance Settings.

Compliance Settings is a singleton resource: there is exactly one per
organization, addressed without an identifier. The `state` field reflects
whether the Compliance API is enabled. An organization with a parent
organization reads the state inherited from the parent's configuration, or
`enabled` if the Compliance API is on for that organization by itself.

#### Headers

- `"anthropic-version": optional string`

  The version of the Claude API you want to use.

  Read more about versioning and our version history [here](https://platform.claude.com/docs/en/api/versioning?sdk=http).

- `"anthropic-beta": optional array of AnthropicBeta`

  Optional. Send `efs-2026-10-01` in this header to use this endpoint's beta features: additional parameters, accepted values and response fields.

  - `string`

  - `"computer-use-2024-10-22"`

  - `"computer-use-2025-01-24"`

  - `"output-128k-2025-02-19"`

  - `"mcp-client-2025-04-04"`

  - `"mcp-client-2025-11-20"`

  - `"dev-full-thinking-2025-05-14"`

  - `"interleaved-thinking-2025-05-14"`

  - `"code-execution-2025-05-22"`

  - `"context-1m-2025-08-07"`

  - `"context-management-2025-06-27"`

  - `"model-context-window-exceeded-2025-08-26"`

  - `"fast-mode-2026-02-01"`

  - `"output-300k-2026-03-24"`

  - `"user-profiles-2026-03-24"`

  - `"user-profiles-2026-08-18"`

  - `"user-profiles-2026-09-04"`

  - `"advisor-tool-2026-03-01"`

  - `"managed-agents-2026-04-01"`

  - `"dreaming-2026-04-21"`

  - `"thinking-token-count-2026-05-13"`

  - `"server-side-fallback-2026-06-01"`

  - `"server-side-fallback-2026-07-01"`

  - `"fallback-credit-2026-06-01"`

  - `"fallback-credit-2026-07-01"`

  - `"agent-memory-2026-07-22"`

  - `"mid-conversation-tool-changes-2026-07-01"`

  - `"compact-2026-01-12"`

  - `"computer-use-2025-11-24"`

  - `"mcp-tunnels-2026-06-22"`

  - `"structured-outputs-2025-11-13"`

  - `"task-budgets-2026-03-13"`

  - `"thinking-display-updates-2026-08-18"`

  - `"mid-conversation-output-config-2026-07-01"`

  - `"thinking-binding-controls-2026-08-01"`

  - `"mid-conversation-system-clear-at-2026-08-21"`

  - `"compact-2026-09-04"`

  - `"inline-tools-2026-09-15"`

  - `"mcp-client-2026-09-15"`

  - `"ce-plugins-2026-09-01"`

  - `"spend-limit-reads-2026-09-26"`

  - `"telemetry-destinations-2026-08-11"`

  - `"webhooks-2026-10-07"`

  - `"admin-user-sign-out-2026-10-08"`

  - `"message-threads-2026-08-12"`

  - `"analytics-usage-cost-2026-08-24"`

  - `"experimental-claude-tag-2026-10-21"`

  - `"admin-ip-allowlist-2026-10-22"`

  - `"ce-claude-code-managed-settings-2026-10-06"`

  - `"ce-connectors-2026-09-16"`

  - `"ce-project-tags-2026-10-09"`

  - `"efs-2026-10-01"`

  - `"google-managed-data-controls-2026-09-01"`

  - `"mcp-client-2026-11-21"`

  - `"platform-efs-attestation-2026-11-05"`

  - `"resumption-2026-10-08"`

  - `"thinking-display-titles-2026-12-01"`

  - `"user-profiles-billing-2026-10-01"`

#### Returns

- `BetaComplianceSettings object`

  - `type: "compliance_settings"`

    default: compliance_settings

  - `state: BetaComplianceSettingsState`

    Whether the Compliance API is enabled for this organization.

    - `BetaComplianceSettingsStateEnabled object`

      - `type: "enabled"`

        default: enabled

    - `BetaComplianceSettingsStateDisabled object`

      - `type: "disabled"`

        default: disabled

  - `access_transparency: optional BetaAccessTransparency`

    Read-only. Whether Access Transparency is on for the organization. Returned only when the request sends the `anthropic-beta: efs-2026-10-01` header and Access Transparency is available to the organization; otherwise omitted. If the status can't be read, getting Compliance Settings returns an error; an update still saves, but then reports `disabled` whatever the real status, so get the settings again to check it.

    - `type: "disabled" or "enabled"`

      - `"disabled"`

      - `"enabled"`

#### Example

```bash
curl https://api.anthropic.com/v1/organizations/compliance_settings \
    -H 'anthropic-version: 2026-10-21' \
    -H "Authorization: Bearer $ANTHROPIC_API_KEY"
```

##### Response (200)

```json
{
  "state": {
    "type": "enabled"
  },
  "type": "compliance_settings",
  "access_transparency": {
    "type": "disabled"
  }
}
```

#### Example (Claude Platform on AWS)

```bash
curl https://aws-external-anthropic.$AWS_REGION.api.aws/v1/organizations/compliance_settings \
    -H 'anthropic-version: 2026-10-21' \
    --aws-sigv4 "aws:amz:$AWS_REGION:aws-external-anthropic" \
    --user "$AWS_ACCESS_KEY_ID:$AWS_SECRET_ACCESS_KEY" \
    -H "x-amz-security-token: $AWS_SESSION_TOKEN" \
    -H "anthropic-workspace-id: $ANTHROPIC_AWS_WORKSPACE_ID"
```

### Update Compliance Settings

**POST** `/v1/organizations/compliance_settings`

Update your organization's Compliance Settings.

Setting `state` to `enabled` turns on the Compliance API and begins
capturing organization activity events. Setting it to `disabled` turns
both off. Access Transparency events are an exception: they are still
captured while the Compliance API is disabled, and the Compliance API
activity feed returns them once it is enabled again. `state` reflects
whether the Compliance API is enabled.

A request that sets `state` to its current value succeeds and leaves the
resource unchanged. Automated provisioning never disables compliance
settings.

A `disabled` request that would turn the Compliance API off can be refused
with a 400 error (`error_code` `compliance_api_in_use`) if the organization
has a feature that requires it. The error message says which feature.

#### Headers

- `"anthropic-version": optional string`

  The version of the Claude API you want to use.

  Read more about versioning and our version history [here](https://platform.claude.com/docs/en/api/versioning?sdk=http).

- `"anthropic-beta": optional array of AnthropicBeta`

  Optional. Send `efs-2026-10-01` in this header to use this endpoint's beta features: additional parameters, accepted values and response fields.

  - `string`

  - `"computer-use-2024-10-22"`

  - `"computer-use-2025-01-24"`

  - `"output-128k-2025-02-19"`

  - `"mcp-client-2025-04-04"`

  - `"mcp-client-2025-11-20"`

  - `"dev-full-thinking-2025-05-14"`

  - `"interleaved-thinking-2025-05-14"`

  - `"code-execution-2025-05-22"`

  - `"context-1m-2025-08-07"`

  - `"context-management-2025-06-27"`

  - `"model-context-window-exceeded-2025-08-26"`

  - `"fast-mode-2026-02-01"`

  - `"output-300k-2026-03-24"`

  - `"user-profiles-2026-03-24"`

  - `"user-profiles-2026-08-18"`

  - `"user-profiles-2026-09-04"`

  - `"advisor-tool-2026-03-01"`

  - `"managed-agents-2026-04-01"`

  - `"dreaming-2026-04-21"`

  - `"thinking-token-count-2026-05-13"`

  - `"server-side-fallback-2026-06-01"`

  - `"server-side-fallback-2026-07-01"`

  - `"fallback-credit-2026-06-01"`

  - `"fallback-credit-2026-07-01"`

  - `"agent-memory-2026-07-22"`

  - `"mid-conversation-tool-changes-2026-07-01"`

  - `"compact-2026-01-12"`

  - `"computer-use-2025-11-24"`

  - `"mcp-tunnels-2026-06-22"`

  - `"structured-outputs-2025-11-13"`

  - `"task-budgets-2026-03-13"`

  - `"thinking-display-updates-2026-08-18"`

  - `"mid-conversation-output-config-2026-07-01"`

  - `"thinking-binding-controls-2026-08-01"`

  - `"mid-conversation-system-clear-at-2026-08-21"`

  - `"compact-2026-09-04"`

  - `"inline-tools-2026-09-15"`

  - `"mcp-client-2026-09-15"`

  - `"ce-plugins-2026-09-01"`

  - `"spend-limit-reads-2026-09-26"`

  - `"telemetry-destinations-2026-08-11"`

  - `"webhooks-2026-10-07"`

  - `"admin-user-sign-out-2026-10-08"`

  - `"message-threads-2026-08-12"`

  - `"analytics-usage-cost-2026-08-24"`

  - `"experimental-claude-tag-2026-10-21"`

  - `"admin-ip-allowlist-2026-10-22"`

  - `"ce-claude-code-managed-settings-2026-10-06"`

  - `"ce-connectors-2026-09-16"`

  - `"ce-project-tags-2026-10-09"`

  - `"efs-2026-10-01"`

  - `"google-managed-data-controls-2026-09-01"`

  - `"mcp-client-2026-11-21"`

  - `"platform-efs-attestation-2026-11-05"`

  - `"resumption-2026-10-08"`

  - `"thinking-display-titles-2026-12-01"`

  - `"user-profiles-billing-2026-10-01"`

#### Body parameters

- `state: BetaComplianceSettingsStateParam`

  Desired state. Accepts the string shorthand "enabled" or "disabled" in place of the object form; the response always returns the canonical object form.

  - `BetaComplianceSettingsStateEnabledParam object`

    - `type: "enabled"`

  - `BetaComplianceSettingsStateDisabledParam object`

    - `type: "disabled"`

#### Returns

- `BetaComplianceSettings object`

  - `type: "compliance_settings"`

    default: compliance_settings

  - `state: BetaComplianceSettingsState`

    Whether the Compliance API is enabled for this organization.

    - `BetaComplianceSettingsStateEnabled object`

      - `type: "enabled"`

        default: enabled

    - `BetaComplianceSettingsStateDisabled object`

      - `type: "disabled"`

        default: disabled

  - `access_transparency: optional BetaAccessTransparency`

    Read-only. Whether Access Transparency is on for the organization. Returned only when the request sends the `anthropic-beta: efs-2026-10-01` header and Access Transparency is available to the organization; otherwise omitted. If the status can't be read, getting Compliance Settings returns an error; an update still saves, but then reports `disabled` whatever the real status, so get the settings again to check it.

    - `type: "disabled" or "enabled"`

      - `"disabled"`

      - `"enabled"`

#### Errors

Any method can also return the general [HTTP errors](https://platform.claude.com/docs/en/api/errors?sdk=http).

Each code below is the value of `error.details.error_code` in the response body.

- `compliance_api_in_use` (HTTP status 400)

  The Compliance API can't be disabled because the organization has a feature that requires it. The error message says which feature. For help, contact Anthropic support.

- `sandbox_egress_restricted` (HTTP status 403)

  The request came from a Claude sandbox with restricted network access, which is not allowed to make this request. Send it from outside the sandbox, or from a sandbox with unrestricted network access.

#### Example

```bash
curl https://api.anthropic.com/v1/organizations/compliance_settings \
    -H 'Content-Type: application/json' \
    -H 'anthropic-version: 2026-10-21' \
    -H "Authorization: Bearer $ANTHROPIC_API_KEY" \
    -d '{
          "state": {
            "type": "enabled"
          }
        }'
```

##### Response (200)

```json
{
  "state": {
    "type": "enabled"
  },
  "type": "compliance_settings",
  "access_transparency": {
    "type": "disabled"
  }
}
```

#### Example (Claude Platform on AWS)

```bash
curl https://aws-external-anthropic.$AWS_REGION.api.aws/v1/organizations/compliance_settings \
    -H 'Content-Type: application/json' \
    -H 'anthropic-version: 2026-10-21' \
    --aws-sigv4 "aws:amz:$AWS_REGION:aws-external-anthropic" \
    --user "$AWS_ACCESS_KEY_ID:$AWS_SECRET_ACCESS_KEY" \
    -H "x-amz-security-token: $AWS_SESSION_TOKEN" \
    -H "anthropic-workspace-id: $ANTHROPIC_AWS_WORKSPACE_ID" \
    -d '{
          "state": {
            "type": "enabled"
          }
        }'
```

## Organization › IP Allowlist

### Get IP Allowlist

**GET** `/v1/organizations/ip_allowlist`

Retrieve the organization's IP allowlist and whether it is enforced.

**Accepted credentials:** in a Claude Enterprise organization, an organization-level Admin API key with the `read:ip_allowlist`, `write:ip_allowlist` or `read:org_audit` scope. In a Claude Console organization, an Admin API key, an OAuth access token with the `org:admin` scope, or a personal key or service account key that isn't scoped to a workspace and whose linked account has the admin role.

While the list is enforced and holds a range, a request from an address outside it returns `403`.

Every request must include the beta header `anthropic-beta: admin-ip-allowlist-2026-10-22`. A request without it, or from an organization not enabled for this beta, returns `404`. The IP Allowlist API is in beta and is available to Claude Enterprise and Claude Console organizations. It is not available to organizations managed through a cloud provider.

#### Headers

- `"anthropic-version": optional string`

  The version of the Claude API you want to use.

  Read more about versioning and our version history [here](https://platform.claude.com/docs/en/api/versioning?sdk=http).

- `"anthropic-beta": array of AnthropicBeta`

  This endpoint is in beta: requests must send `admin-ip-allowlist-2026-10-22` in this header.

  - `string`

  - `"computer-use-2024-10-22"`

  - `"computer-use-2025-01-24"`

  - `"output-128k-2025-02-19"`

  - `"mcp-client-2025-04-04"`

  - `"mcp-client-2025-11-20"`

  - `"dev-full-thinking-2025-05-14"`

  - `"interleaved-thinking-2025-05-14"`

  - `"code-execution-2025-05-22"`

  - `"context-1m-2025-08-07"`

  - `"context-management-2025-06-27"`

  - `"model-context-window-exceeded-2025-08-26"`

  - `"fast-mode-2026-02-01"`

  - `"output-300k-2026-03-24"`

  - `"user-profiles-2026-03-24"`

  - `"user-profiles-2026-08-18"`

  - `"user-profiles-2026-09-04"`

  - `"advisor-tool-2026-03-01"`

  - `"managed-agents-2026-04-01"`

  - `"dreaming-2026-04-21"`

  - `"thinking-token-count-2026-05-13"`

  - `"server-side-fallback-2026-06-01"`

  - `"server-side-fallback-2026-07-01"`

  - `"fallback-credit-2026-06-01"`

  - `"fallback-credit-2026-07-01"`

  - `"agent-memory-2026-07-22"`

  - `"mid-conversation-tool-changes-2026-07-01"`

  - `"compact-2026-01-12"`

  - `"computer-use-2025-11-24"`

  - `"mcp-tunnels-2026-06-22"`

  - `"structured-outputs-2025-11-13"`

  - `"task-budgets-2026-03-13"`

  - `"thinking-display-updates-2026-08-18"`

  - `"mid-conversation-output-config-2026-07-01"`

  - `"thinking-binding-controls-2026-08-01"`

  - `"mid-conversation-system-clear-at-2026-08-21"`

  - `"compact-2026-09-04"`

  - `"inline-tools-2026-09-15"`

  - `"mcp-client-2026-09-15"`

  - `"ce-plugins-2026-09-01"`

  - `"spend-limit-reads-2026-09-26"`

  - `"telemetry-destinations-2026-08-11"`

  - `"webhooks-2026-10-07"`

  - `"admin-user-sign-out-2026-10-08"`

  - `"message-threads-2026-08-12"`

  - `"analytics-usage-cost-2026-08-24"`

  - `"experimental-claude-tag-2026-10-21"`

  - `"admin-ip-allowlist-2026-10-22"`

  - `"ce-claude-code-managed-settings-2026-10-06"`

  - `"ce-connectors-2026-09-16"`

  - `"ce-project-tags-2026-10-09"`

  - `"efs-2026-10-01"`

  - `"google-managed-data-controls-2026-09-01"`

  - `"mcp-client-2026-11-21"`

  - `"platform-efs-attestation-2026-11-05"`

  - `"resumption-2026-10-08"`

  - `"thinking-display-titles-2026-12-01"`

  - `"user-profiles-billing-2026-10-01"`

#### Returns

- `BetaIPAllowlist object`

  The organization's IP allowlist.

  - `type: "ip_allowlist"`

    default: ip_allowlist

  - `enforcement: BetaIPAllowlistEnforcement`

    Whether the list is enforced. Read-only: turn enforcement on or off in the organization's settings.

    - `BetaIPAllowlistEnforcementEnabled object`

      The organization's allowlist is enforced.

      - `type: "enabled"`

        default: enabled

      - `admin_access: BetaIPAllowlistAdminAccess`

        Whether people who manage the list may open its settings page from an address outside it, where that page is available. This does not exempt API keys.

        - `BetaIPAllowlistAdminAccessAnyAddress object`

          People who manage the list may open its settings page from any address.

          - `type: "any_address"`

            default: any_address

        - `BetaIPAllowlistAdminAccessListedAddressesOnly object`

          People who manage the list must open its settings page from a listed address.

          - `type: "listed_addresses_only"`

            default: listed_addresses_only

    - `BetaIPAllowlistEnforcementDisabled object`

      The organization's allowlist is not enforced.

      - `type: "disabled"`

        default: disabled

  - `ip_ranges: array of string`

    The allowed ranges in CIDR notation, sorted by their text.

  - `ip_ranges_version: string`

    An opaque version of `ip_ranges`. Send it with a replace, so that the replace cannot overwrite a change made since this read.

#### Errors

Any method can also return the general [HTTP errors](https://platform.claude.com/docs/en/api/errors?sdk=http).

Each code below is the value of `error.details.error_code` in the response body.

- `organization_type_not_supported` (HTTP status 400)

  The endpoint does not support the organization's type. Each endpoint's description says which organization types it supports.

- `ip_not_in_allowed_range` (HTTP status 403)

  The organization's IP allowlist is enforced, and the request came from an address outside it or from an unknown address.

- `sandbox_egress_restricted` (HTTP status 403)

  The request came from a Claude sandbox with restricted network access, which is not allowed to make this request. Send it from outside the sandbox, or from a sandbox with unrestricted network access.

#### Example

```bash
curl https://api.anthropic.com/v1/organizations/ip_allowlist \
    -H 'anthropic-version: 2026-10-21' \
    -H 'anthropic-beta: admin-ip-allowlist-2026-10-22' \
    -H "Authorization: Bearer $ANTHROPIC_API_KEY"
```

##### Response (200)

```json
{
  "enforcement": {
    "admin_access": {
      "type": "any_address"
    },
    "type": "enabled"
  },
  "ip_ranges": [
    "192.0.2.0/24",
    "2001:db8::/48"
  ],
  "ip_ranges_version": "308c1d686d21b8f5ba8ad995ce27a5c68ffb2278b0979e6446406b4fdb02a5ae",
  "type": "ip_allowlist"
}
```

### Replace IP Allowlist

**POST** `/v1/organizations/ip_allowlist`

Replace the organization's IP allowlist with a new list, in one atomic write. Ranges the request leaves out are removed. This does not turn enforcement on or off.

Send the `ip_ranges_version` from the read the change is based on. If the list has changed since then and the request would change it, the request returns `409` with the error code `ip_allowlist_version_mismatch`: read the list again, reapply your change to it, and send the new version.

While the list is enforced, it cannot be empty and must include the address the request comes from. Only that address is checked, so a replace can shut out your other systems. A change normally applies within about 15 minutes and can take longer. Until then, a removed range can still be accepted and an added one refused, so wait before you move traffic to a new range.

A request cannot grow the list past 1,000 ranges, and a new range can be no broader than `/8` in IPv4 or `/32` in IPv6. One request can add and remove up to 450 ranges in total, so make a larger change over several requests.

An SDK can retry a request by itself, so an error can follow an attempt that applied. Wait a few seconds and read the list before you retry.

**Accepted credentials:** in a Claude Enterprise organization, an organization-level Admin API key with the `write:ip_allowlist` scope. In a Claude Console organization, an Admin API key, an OAuth access token with the `org:admin` scope, or a personal key or service account key that isn't scoped to a workspace and whose linked account has the admin role.

While the list is enforced and holds a range, a request from an address outside it returns `403`.

Every request must include the beta header `anthropic-beta: admin-ip-allowlist-2026-10-22`. A request without it, or from an organization not enabled for this beta, returns `404`. The IP Allowlist API is in beta and is available to Claude Enterprise and Claude Console organizations. It is not available to organizations managed through a cloud provider.

#### Headers

- `"anthropic-version": optional string`

  The version of the Claude API you want to use.

  Read more about versioning and our version history [here](https://platform.claude.com/docs/en/api/versioning?sdk=http).

- `"anthropic-beta": array of AnthropicBeta`

  This endpoint is in beta: requests must send `admin-ip-allowlist-2026-10-22` in this header.

  - `string`

  - `"computer-use-2024-10-22"`

  - `"computer-use-2025-01-24"`

  - `"output-128k-2025-02-19"`

  - `"mcp-client-2025-04-04"`

  - `"mcp-client-2025-11-20"`

  - `"dev-full-thinking-2025-05-14"`

  - `"interleaved-thinking-2025-05-14"`

  - `"code-execution-2025-05-22"`

  - `"context-1m-2025-08-07"`

  - `"context-management-2025-06-27"`

  - `"model-context-window-exceeded-2025-08-26"`

  - `"fast-mode-2026-02-01"`

  - `"output-300k-2026-03-24"`

  - `"user-profiles-2026-03-24"`

  - `"user-profiles-2026-08-18"`

  - `"user-profiles-2026-09-04"`

  - `"advisor-tool-2026-03-01"`

  - `"managed-agents-2026-04-01"`

  - `"dreaming-2026-04-21"`

  - `"thinking-token-count-2026-05-13"`

  - `"server-side-fallback-2026-06-01"`

  - `"server-side-fallback-2026-07-01"`

  - `"fallback-credit-2026-06-01"`

  - `"fallback-credit-2026-07-01"`

  - `"agent-memory-2026-07-22"`

  - `"mid-conversation-tool-changes-2026-07-01"`

  - `"compact-2026-01-12"`

  - `"computer-use-2025-11-24"`

  - `"mcp-tunnels-2026-06-22"`

  - `"structured-outputs-2025-11-13"`

  - `"task-budgets-2026-03-13"`

  - `"thinking-display-updates-2026-08-18"`

  - `"mid-conversation-output-config-2026-07-01"`

  - `"thinking-binding-controls-2026-08-01"`

  - `"mid-conversation-system-clear-at-2026-08-21"`

  - `"compact-2026-09-04"`

  - `"inline-tools-2026-09-15"`

  - `"mcp-client-2026-09-15"`

  - `"ce-plugins-2026-09-01"`

  - `"spend-limit-reads-2026-09-26"`

  - `"telemetry-destinations-2026-08-11"`

  - `"webhooks-2026-10-07"`

  - `"admin-user-sign-out-2026-10-08"`

  - `"message-threads-2026-08-12"`

  - `"analytics-usage-cost-2026-08-24"`

  - `"experimental-claude-tag-2026-10-21"`

  - `"admin-ip-allowlist-2026-10-22"`

  - `"ce-claude-code-managed-settings-2026-10-06"`

  - `"ce-connectors-2026-09-16"`

  - `"ce-project-tags-2026-10-09"`

  - `"efs-2026-10-01"`

  - `"google-managed-data-controls-2026-09-01"`

  - `"mcp-client-2026-11-21"`

  - `"platform-efs-attestation-2026-11-05"`

  - `"resumption-2026-10-08"`

  - `"thinking-display-titles-2026-12-01"`

  - `"user-profiles-billing-2026-10-01"`

#### Body parameters

- `ip_ranges: array of string`

  Every range the list should hold, each an IPv4 or IPv6 range in CIDR notation or a single address. The response returns each range in a normalized form, so `10.0.0.5/24` becomes `10.0.0.0/24`.

  maxItems: 5000

- `ip_ranges_version: string`

  The `ip_ranges_version` from the read or replace this change is based on.

#### Returns

- `BetaIPAllowlist object`

  The organization's IP allowlist.

  - `type: "ip_allowlist"`

    default: ip_allowlist

  - `enforcement: BetaIPAllowlistEnforcement`

    Whether the list is enforced. Read-only: turn enforcement on or off in the organization's settings.

    - `BetaIPAllowlistEnforcementEnabled object`

      The organization's allowlist is enforced.

      - `type: "enabled"`

        default: enabled

      - `admin_access: BetaIPAllowlistAdminAccess`

        Whether people who manage the list may open its settings page from an address outside it, where that page is available. This does not exempt API keys.

        - `BetaIPAllowlistAdminAccessAnyAddress object`

          People who manage the list may open its settings page from any address.

          - `type: "any_address"`

            default: any_address

        - `BetaIPAllowlistAdminAccessListedAddressesOnly object`

          People who manage the list must open its settings page from a listed address.

          - `type: "listed_addresses_only"`

            default: listed_addresses_only

    - `BetaIPAllowlistEnforcementDisabled object`

      The organization's allowlist is not enforced.

      - `type: "disabled"`

        default: disabled

  - `ip_ranges: array of string`

    The allowed ranges in CIDR notation, sorted by their text.

  - `ip_ranges_version: string`

    An opaque version of `ip_ranges`. Send it with a replace, so that the replace cannot overwrite a change made since this read.

#### Errors

Any method can also return the general [HTTP errors](https://platform.claude.com/docs/en/api/errors?sdk=http).

Each code below is the value of `error.details.error_code` in the response body.

- `ip_allowlist_cannot_remove_last_range` (HTTP status 400)

  The list cannot be empty while it is enforced. Add a range, or turn enforcement off first.

- `ip_allowlist_duplicate_range` (HTTP status 400)

  Two elements of `ip_ranges` are the same network.

- `ip_allowlist_range_too_broad` (HTTP status 400)

  A range the request adds is broader than the API accepts.

- `ip_allowlist_too_many_changes` (HTTP status 400)

  The request adds and removes more ranges than one request can. Make the change over several requests.

- `ip_allowlist_too_many_ranges` (HTTP status 400)

  The list would grow past the most ranges it can hold.

- `ip_allowlist_would_lock_out` (HTTP status 400)

  The list is enforced, and the new list leaves out the address the request came from.

- `organization_type_not_supported` (HTTP status 400)

  The endpoint does not support the organization's type. Each endpoint's description says which organization types it supports.

- `ip_allowlist_changes_disabled` (HTTP status 403)

  Anthropic sets this organization's IP allowlist, so only Anthropic support can change it.

- `ip_not_in_allowed_range` (HTTP status 403)

  The organization's IP allowlist is enforced, and the request came from an address outside it or from an unknown address.

- `sandbox_egress_restricted` (HTTP status 403)

  The request came from a Claude sandbox with restricted network access, which is not allowed to make this request. Send it from outside the sandbox, or from a sandbox with unrestricted network access.

- `ip_allowlist_busy` (HTTP status 409)

  Other changes to the organization were in progress, so nothing was saved. Repeat the request.

- `ip_allowlist_version_mismatch` (HTTP status 409)

  The list has changed since `ip_ranges_version` was read, so nothing was saved. Read the list again.

#### Example

```bash
curl https://api.anthropic.com/v1/organizations/ip_allowlist \
    -H 'Content-Type: application/json' \
    -H 'anthropic-version: 2026-10-21' \
    -H 'anthropic-beta: admin-ip-allowlist-2026-10-22' \
    -H "Authorization: Bearer $ANTHROPIC_API_KEY" \
    -d '{
          "ip_ranges": [
            "192.0.2.0/24",
            "2001:db8::/48"
          ],
          "ip_ranges_version": "308c1d686d21b8f5ba8ad995ce27a5c68ffb2278b0979e6446406b4fdb02a5ae"
        }'
```

##### Response (200)

```json
{
  "enforcement": {
    "admin_access": {
      "type": "any_address"
    },
    "type": "enabled"
  },
  "ip_ranges": [
    "192.0.2.0/24",
    "2001:db8::/48"
  ],
  "ip_ranges_version": "308c1d686d21b8f5ba8ad995ce27a5c68ffb2278b0979e6446406b4fdb02a5ae",
  "type": "ip_allowlist"
}
```

## Organization › Usage Report

### Get Messages Usage Report

**GET** `/v1/organizations/usage_report/messages`

[Legacy] Get a report of your organization's Messages API usage, aggregated into time buckets.

This endpoint is part of the legacy Usage and Cost API. For new integrations, use [`GET /v1/organizations/analytics/usage`](https://platform.claude.com/docs/en/api/beta/organization/analytics/usage/list?sdk=http) in the Usage and Cost Analytics API instead. To move an existing integration, see [Migrate from the Usage and Cost API](https://platform.claude.com/docs/en/manage-claude/usage-cost-analytics-api?sdk=http#migrate-from-usage-cost-api).

#### Query parameters

- `starting_at: string`

  Time buckets that start on or after this RFC 3339 timestamp will be returned.
  Each time bucket will be snapped to the start of the minute/hour/day in UTC.

  format: date-time

- `"account_ids[]": optional array of string`

  Restrict usage returned to the specified user account ID(s).

- `"api_key_ids[]": optional array of string`

  Restrict usage returned to the specified API key ID(s).

- `bucket_width: optional "1d" or "1h" or "1m"`

  Time granularity of the response data.

  default: 1d

  - `"1d"`

  - `"1h"`

  - `"1m"`

- `"context_window[]": optional array of BetaAnalyticsContextWindow`

  Restrict usage returned to the specified context window(s). See the `context_window` response field for how a request is classified.

  - `"0-200k"`

  - `"200k-1M"`

- `ending_at: optional string`

  Time buckets that end before this RFC 3339 timestamp will be returned.

  format: date-time

- `"group_by[]": optional array of "account_id" or "api_key_id" or "context_window" or 6 more`

  Group by any subset of the available options.

  - `"account_id"`

  - `"api_key_id"`

  - `"context_window"`

  - `"inference_geo"`

  - `"model"`

  - `"service_account_id"`

  - `"service_tier"`

  - `"speed"`

  - `"workspace_id"`

- `"inference_geos[]": optional array of BetaAnalyticsInferenceGeoFilter`

  Restrict usage returned to the specified inference geo(s). Use `not_available` for models that do not support specifying `inference_geo`.

  - `"global"`

  - `"not_available"`

  - `"us"`

- `limit: optional number`

  Maximum number of time buckets to return in the response.

  The default and max limits depend on `bucket_width`:
  • `"1d"`: Default of 7 days, maximum of 31 days
  • `"1h"`: Default of 24 hours, maximum of 168 hours
  • `"1m"`: Default of 60 minutes, maximum of 1440 minutes

- `"models[]": optional array of string`

  Restrict usage returned to the specified model(s).

- `page: optional string`

  Optionally set to the `next_page` token from the previous response.

- `"service_account_ids[]": optional array of string`

  Restrict usage returned to the specified service account ID(s).

- `"service_tiers[]": optional array of BetaAnalyticsServiceTier`

  Restrict usage returned to the specified service tier(s).

  - `"batch"`

  - `"flex"`

  - `"flex_discount"`

  - `"priority"`

  - `"priority_on_demand"`

  - `"standard"`

- `"speeds[]": optional array of "standard" or "fast"`

  Restrict usage returned to the specified speed(s).

  - `"standard"`

  - `"fast"`

- `"workspace_ids[]": optional array of string`

  Restrict usage returned to the specified workspace ID(s).

#### Headers

- `"anthropic-version": optional string`

  The version of the Claude API you want to use.

  Read more about versioning and our version history [here](https://platform.claude.com/docs/en/api/versioning?sdk=http).

- `"anthropic-beta": optional array of AnthropicBeta`

  Optional header to specify the beta version(s) you want to use.

  - `string`

  - `"computer-use-2024-10-22"`

  - `"computer-use-2025-01-24"`

  - `"output-128k-2025-02-19"`

  - `"mcp-client-2025-04-04"`

  - `"mcp-client-2025-11-20"`

  - `"dev-full-thinking-2025-05-14"`

  - `"interleaved-thinking-2025-05-14"`

  - `"code-execution-2025-05-22"`

  - `"context-1m-2025-08-07"`

  - `"context-management-2025-06-27"`

  - `"model-context-window-exceeded-2025-08-26"`

  - `"fast-mode-2026-02-01"`

  - `"output-300k-2026-03-24"`

  - `"user-profiles-2026-03-24"`

  - `"user-profiles-2026-08-18"`

  - `"user-profiles-2026-09-04"`

  - `"advisor-tool-2026-03-01"`

  - `"managed-agents-2026-04-01"`

  - `"dreaming-2026-04-21"`

  - `"thinking-token-count-2026-05-13"`

  - `"server-side-fallback-2026-06-01"`

  - `"server-side-fallback-2026-07-01"`

  - `"fallback-credit-2026-06-01"`

  - `"fallback-credit-2026-07-01"`

  - `"agent-memory-2026-07-22"`

  - `"mid-conversation-tool-changes-2026-07-01"`

  - `"compact-2026-01-12"`

  - `"computer-use-2025-11-24"`

  - `"mcp-tunnels-2026-06-22"`

  - `"structured-outputs-2025-11-13"`

  - `"task-budgets-2026-03-13"`

  - `"thinking-display-updates-2026-08-18"`

  - `"mid-conversation-output-config-2026-07-01"`

  - `"thinking-binding-controls-2026-08-01"`

  - `"mid-conversation-system-clear-at-2026-08-21"`

  - `"compact-2026-09-04"`

  - `"inline-tools-2026-09-15"`

  - `"mcp-client-2026-09-15"`

  - `"ce-plugins-2026-09-01"`

  - `"spend-limit-reads-2026-09-26"`

  - `"telemetry-destinations-2026-08-11"`

  - `"webhooks-2026-10-07"`

  - `"admin-user-sign-out-2026-10-08"`

  - `"message-threads-2026-08-12"`

  - `"analytics-usage-cost-2026-08-24"`

  - `"experimental-claude-tag-2026-10-21"`

  - `"admin-ip-allowlist-2026-10-22"`

  - `"ce-claude-code-managed-settings-2026-10-06"`

  - `"ce-connectors-2026-09-16"`

  - `"ce-project-tags-2026-10-09"`

  - `"efs-2026-10-01"`

  - `"google-managed-data-controls-2026-09-01"`

  - `"mcp-client-2026-11-21"`

  - `"platform-efs-attestation-2026-11-05"`

  - `"resumption-2026-10-08"`

  - `"thinking-display-titles-2026-12-01"`

  - `"user-profiles-billing-2026-10-01"`

#### Returns

- `BetaMessagesUsageReport object`

  - `data: array of object`

    List of time buckets for this page, oldest first: one per `bucket_width` interval, including intervals with no usage (their `results` list is empty). A page holds at most `limit` buckets.

    - `ending_at: string`

      End of the time bucket (exclusive) in RFC 3339 format.

      format: date-time

    - `results: array of object`

      List of usage items for this time bucket.  There may be multiple items if one or more `group_by[]` parameters are specified.

      - `account_id: string or null`

        ID of the user account that made the request. `null` if not grouping by account or if no user account made the request.

      - `api_key_id: string or null`

        ID of the API key used. `null` if not grouping by API key or if the request did not use an API key, as with usage in the Claude Console or from most Claude Managed Agents sessions.

      - `cache_creation: BetaCacheCreation`

        The number of input tokens for cache creation.

        - `ephemeral_1h_input_tokens: number`

          The number of input tokens used to create the 1 hour cache entry.

          default: 0, minimum: 0

        - `ephemeral_5m_input_tokens: number`

          The number of input tokens used to create the 5 minute cache entry.

          default: 0, minimum: 0

      - `cache_read_input_tokens: number`

        The number of input tokens read from the cache.

      - `context_window: BetaAnalyticsContextWindow or null`

        Context window used. `null` if not grouping by context window.

        A request is classified by comparing its prompt size with its model's own long-context boundary, the same boundary that billing uses. The two values are labels for the two classes, not literal ranges: where a model's boundary is below 200k, a request whose prompt exceeds that boundary is reported under `200k-1M`, and a `0-200k` filter does not return it. Where the report cannot determine a model's boundary, it uses 200k instead. Usage stored before this classification took effect may still be reported under its earlier value, at any `bucket_width`, until it expires. Billed amounts are not affected.

        - `"0-200k"`

        - `"200k-1M"`

      - `inference_geo: BetaAnalyticsInferenceGeoFilter or null`

        Inference geo used matching requests' `inference_geo` parameter if set, otherwise the workspace's `default_inference_geo`.
        For models that do not support specifying `inference_geo` the value is `"not_available"`. Always `null` if not grouping by inference geo.

        - `"global"`

        - `"not_available"`

        - `"us"`

      - `model: string or null`

        Model used. `null` if not grouping by model.

      - `output_tokens: number`

        The number of output tokens generated.

      - `server_tool_use: BetaAnalyticsServerToolUse`

        Server-side tool usage metrics.

        - `web_search_requests: number`

          The number of web search requests made.

      - `service_account_id: string or null`

        ID of the service account that made the request. `null` if not grouping by service account or if no service account made the request. This can be the ID of an Anthropic-managed service account, such as one that runs Claude Managed Agents sessions, which the Service Accounts endpoints do not return.

      - `service_tier: BetaAnalyticsServiceTier or null`

        Service tier used. `null` if not grouping by service tier.

        - `"batch"`

        - `"flex"`

        - `"flex_discount"`

        - `"priority"`

        - `"priority_on_demand"`

        - `"standard"`

      - `speed: "standard" or "fast" or null`

        Speed of the usage. `null` if not grouping by speed.

        - `"standard"`

        - `"fast"`

      - `uncached_input_tokens: number`

        The number of uncached input tokens processed.

      - `workspace_id: string or null`

        ID of the Workspace used. `null` if not grouping by workspace or for the default workspace.

    - `starting_at: string`

      Start of the time bucket (inclusive) in RFC 3339 format.

      format: date-time

  - `has_more: boolean`

    Indicates if there are more results.

  - `next_page: string or null`

    Opaque cursor for the next page, or `null` when `has_more` is false. Pass it as the `page` parameter in the next request.

#### Example

```bash
curl -G https://api.anthropic.com/v1/organizations/usage_report/messages \
    -H 'anthropic-version: 2026-10-21' \
    -H "Authorization: Bearer $ANTHROPIC_API_KEY" \
    -d 'starting_at=2024-10-30T23:58:27.427722Z'
```

##### Response (200)

```json
{
  "data": [
    {
      "ending_at": "2025-08-02T00:00:00Z",
      "results": [
        {
          "account_id": "user_01WxYzAbCdEfGhJkMnPqRsTu",
          "api_key_id": "apikey_01BcDeFgHjKmNpQrStUvWxYz",
          "cache_creation": {
            "ephemeral_1h_input_tokens": 0,
            "ephemeral_5m_input_tokens": 0
          },
          "cache_read_input_tokens": 200,
          "context_window": "0-200k",
          "inference_geo": "global",
          "model": "claude-opus-5-5",
          "output_tokens": 500,
          "server_tool_use": {
            "web_search_requests": 10
          },
          "service_account_id": "svac_01Hk3R9TWxq7CfQak00OiVw4",
          "service_tier": "standard",
          "speed": "standard",
          "uncached_input_tokens": 1500,
          "workspace_id": "wrkspc_01AbCdEfGhJkLmNpQrStUvWx"
        }
      ],
      "starting_at": "2025-08-01T00:00:00Z"
    }
  ],
  "has_more": true,
  "next_page": "page_MjAyNS0wNS0xNFQwMDowMDowMFo="
}
```

#### Example (Google Cloud, Anthropic managed)

```bash
curl -G https://claude.googleapis.com/v1/projects/$ANTHROPIC_GOOGLE_CLOUD_PROJECT/locations/global/claudeOrganization/invoke/v1/organizations/usage_report/messages \
    -H 'anthropic-version: 2026-10-21' \
    -H "Authorization: Bearer $(gcloud auth application-default print-access-token)" \
    -d 'starting_at=2024-10-30T23:58:27.427722Z'
```

### Get Claude Code Usage Report

**GET** `/v1/organizations/usage_report/claude_code`

Retrieve daily aggregated usage metrics for Claude Code users.
Enables organizations to analyze developer productivity and build custom dashboards.

#### Query parameters

- `starting_at: string`

  UTC date in YYYY-MM-DD format. Returns metrics for this single day only.

  format: date, pattern: ^\d{4}-\d{2}-\d{2}$

- `limit: optional number`

  Number of records per page (default: 20, max: 1000).

  default: 20, minimum: 1, maximum: 1000

- `page: optional string`

  Opaque cursor token from previous response's `next_page` field.

#### Headers

- `"anthropic-version": optional string`

  The version of the Claude API you want to use.

  Read more about versioning and our version history [here](https://platform.claude.com/docs/en/api/versioning?sdk=http).

#### Returns

- `BetaClaudeCodeUsageReport object`

  - `data: array of object`

    List of Claude Code usage records for the requested date.

    - `actor: UserActor or APIActor`

      The user or API key that performed the Claude Code actions.

      - `UserActor object`

        - `type: "user_actor"`

          Actor type. Always `"user_actor"` for a user.

        - `email_address: string`

          Email address of the user who performed Claude Code actions.

      - `APIActor object`

        - `type: "api_actor"`

          Actor type. Always `"api_actor"` for an API key.

        - `api_key_name: string`

          Name of the API key used to perform Claude Code actions.

    - `core_metrics: object`

      Core productivity metrics measuring Claude Code usage and impact.

      - `commits_by_claude_code: number`

        Number of git commits created through Claude Code's commit functionality.

      - `lines_of_code: object`

        Statistics on code changes made through Claude Code.

        - `added: number`

          Total number of lines of code added across all files by Claude Code.

        - `removed: number`

          Total number of lines of code removed across all files by Claude Code.

      - `num_sessions: number`

        Number of distinct Claude Code sessions initiated by this actor.

      - `pull_requests_by_claude_code: number`

        Number of pull requests created through Claude Code's PR functionality.

    - `customer_type: "api" or "subscription"`

      Type of customer account (api for API customers, subscription for Pro/Team customers).

      - `"api"`

      - `"subscription"`

    - `date: string`

      UTC day the usage metrics cover, as an RFC 3339 timestamp at midnight UTC
      (for example `2025-08-08T00:00:00Z`).

      format: date-time

    - `is_remote: boolean`

      Whether the usage came from remote Claude Code sessions, such as Claude Code
      on the web. Remote and local usage are reported as separate rows.

    - `model_breakdown: array of object`

      Token usage and cost breakdown by AI model used.

      - `estimated_cost: object`

        Estimated cost for using this model

        - `amount: number`

          Estimated cost amount in minor currency units (e.g., cents for USD).

        - `currency: string`

          Currency code for the estimated cost (e.g., 'USD').

      - `model: string`

        Name of the AI model used for Claude Code interactions.

      - `tokens: object`

        Token usage breakdown for this model

        - `cache_creation: number`

          Number of cache creation tokens consumed by this model.

        - `cache_read: number`

          Number of cache read tokens consumed by this model.

        - `input: number`

          Number of input tokens consumed by this model.

        - `output: number`

          Number of output tokens generated by this model.

    - `organization_id: string`

      ID of the organization that owns the Claude Code usage.

    - `terminal_type: string`

      Type of terminal or environment where Claude Code was used.

    - `tool_actions: map[object]`

      Breakdown of tool action acceptance and rejection rates by tool type.

      - `accepted: number`

        Number of tool action proposals that the user accepted.

      - `rejected: number`

        Number of tool action proposals that the user rejected.

    - `subscription_type: optional "enterprise" or "team" or null`

      Subscription tier for subscription customers. `null` for API customers.

      - `"enterprise"`

      - `"team"`

  - `has_more: boolean`

    True if there are more records available beyond the current page.

  - `next_page: string or null`

    Opaque cursor token for fetching the next page of results, or null if no more pages are available.

#### Example

```bash
curl -G https://api.anthropic.com/v1/organizations/usage_report/claude_code \
    -H 'anthropic-version: 2026-10-21' \
    -H "Authorization: Bearer $ANTHROPIC_API_KEY" \
    -d 'starting_at=2026-07-01'
```

##### Response (200)

```json
{
  "data": [
    {
      "actor": {
        "email_address": "user@example.com",
        "type": "user_actor"
      },
      "core_metrics": {
        "commits_by_claude_code": 8,
        "lines_of_code": {
          "added": 342,
          "removed": 128
        },
        "num_sessions": 15,
        "pull_requests_by_claude_code": 2
      },
      "customer_type": "api",
      "date": "2025-08-08T00:00:00Z",
      "is_remote": false,
      "model_breakdown": [
        {
          "estimated_cost": {
            "amount": 186,
            "currency": "USD"
          },
          "model": "claude-opus-5-5",
          "tokens": {
            "cache_creation": 2340,
            "cache_read": 8790,
            "input": 45230,
            "output": 12450
          }
        },
        {
          "estimated_cost": {
            "amount": 42,
            "currency": "USD"
          },
          "model": "claude-sonnet-5-5",
          "tokens": {
            "cache_creation": 890,
            "cache_read": 3420,
            "input": 23100,
            "output": 5680
          }
        }
      ],
      "organization_id": "12345678-1234-5678-1234-567812345678",
      "terminal_type": "iTerm.app",
      "tool_actions": {
        "edit_tool": {
          "accepted": 25,
          "rejected": 3
        },
        "multi_edit_tool": {
          "accepted": 12,
          "rejected": 1
        },
        "notebook_edit_tool": {
          "accepted": 5,
          "rejected": 2
        },
        "write_tool": {
          "accepted": 8,
          "rejected": 0
        }
      },
      "subscription_type": "enterprise"
    }
  ],
  "has_more": true,
  "next_page": "page_MjAyNS0wNS0xNFQwMDowMDowMFo="
}
```

## Organization › Cost Report

### Get Cost Report

**GET** `/v1/organizations/cost_report`

[Legacy] Get a report of your organization's Claude API costs in USD, aggregated into daily buckets.

This endpoint is part of the legacy Usage and Cost API. For new integrations, use [`GET /v1/organizations/analytics/cost`](https://platform.claude.com/docs/en/api/beta/organization/analytics/cost/list?sdk=http) in the Usage and Cost Analytics API instead. To move an existing integration, see [Migrate from the Usage and Cost API](https://platform.claude.com/docs/en/manage-claude/usage-cost-analytics-api?sdk=http#migrate-from-usage-cost-api).

#### Query parameters

- `starting_at: string`

  Time buckets that start on or after this RFC 3339 timestamp will be returned.
  Each time bucket will be snapped to the start of the minute/hour/day in UTC.

  format: date-time

- `bucket_width: optional "1d"`

  Time granularity of the response data.

  default: 1d

- `ending_at: optional string`

  Time buckets that end before this RFC 3339 timestamp will be returned.

  format: date-time

- `"group_by[]": optional array of "description" or "workspace_id"`

  Group by any subset of the available options.

  - `"description"`

  - `"workspace_id"`

- `limit: optional number`

  Maximum number of time buckets to return in the response.

  default: 7, minimum: 1, maximum: 31

- `page: optional string`

  Optionally set to the `next_page` token from the previous response.

#### Headers

- `"anthropic-version": optional string`

  The version of the Claude API you want to use.

  Read more about versioning and our version history [here](https://platform.claude.com/docs/en/api/versioning?sdk=http).

- `"anthropic-beta": optional array of AnthropicBeta`

  Optional header to specify the beta version(s) you want to use.

  - `string`

  - `"computer-use-2024-10-22"`

  - `"computer-use-2025-01-24"`

  - `"output-128k-2025-02-19"`

  - `"mcp-client-2025-04-04"`

  - `"mcp-client-2025-11-20"`

  - `"dev-full-thinking-2025-05-14"`

  - `"interleaved-thinking-2025-05-14"`

  - `"code-execution-2025-05-22"`

  - `"context-1m-2025-08-07"`

  - `"context-management-2025-06-27"`

  - `"model-context-window-exceeded-2025-08-26"`

  - `"fast-mode-2026-02-01"`

  - `"output-300k-2026-03-24"`

  - `"user-profiles-2026-03-24"`

  - `"user-profiles-2026-08-18"`

  - `"user-profiles-2026-09-04"`

  - `"advisor-tool-2026-03-01"`

  - `"managed-agents-2026-04-01"`

  - `"dreaming-2026-04-21"`

  - `"thinking-token-count-2026-05-13"`

  - `"server-side-fallback-2026-06-01"`

  - `"server-side-fallback-2026-07-01"`

  - `"fallback-credit-2026-06-01"`

  - `"fallback-credit-2026-07-01"`

  - `"agent-memory-2026-07-22"`

  - `"mid-conversation-tool-changes-2026-07-01"`

  - `"compact-2026-01-12"`

  - `"computer-use-2025-11-24"`

  - `"mcp-tunnels-2026-06-22"`

  - `"structured-outputs-2025-11-13"`

  - `"task-budgets-2026-03-13"`

  - `"thinking-display-updates-2026-08-18"`

  - `"mid-conversation-output-config-2026-07-01"`

  - `"thinking-binding-controls-2026-08-01"`

  - `"mid-conversation-system-clear-at-2026-08-21"`

  - `"compact-2026-09-04"`

  - `"inline-tools-2026-09-15"`

  - `"mcp-client-2026-09-15"`

  - `"ce-plugins-2026-09-01"`

  - `"spend-limit-reads-2026-09-26"`

  - `"telemetry-destinations-2026-08-11"`

  - `"webhooks-2026-10-07"`

  - `"admin-user-sign-out-2026-10-08"`

  - `"message-threads-2026-08-12"`

  - `"analytics-usage-cost-2026-08-24"`

  - `"experimental-claude-tag-2026-10-21"`

  - `"admin-ip-allowlist-2026-10-22"`

  - `"ce-claude-code-managed-settings-2026-10-06"`

  - `"ce-connectors-2026-09-16"`

  - `"ce-project-tags-2026-10-09"`

  - `"efs-2026-10-01"`

  - `"google-managed-data-controls-2026-09-01"`

  - `"mcp-client-2026-11-21"`

  - `"platform-efs-attestation-2026-11-05"`

  - `"resumption-2026-10-08"`

  - `"thinking-display-titles-2026-12-01"`

  - `"user-profiles-billing-2026-10-01"`

#### Returns

- `BetaCostReport object`

  - `data: array of object`

    List of time buckets for this page, oldest first: one per `bucket_width` interval, including intervals with no costs (their `results` list is empty). A page holds at most `limit` buckets.

    - `ending_at: string`

      End of the time bucket (exclusive) in RFC 3339 format.

      format: date-time

    - `results: array of object`

      List of cost items for this time bucket. There may be multiple items if one or more `group_by[]` parameters are specified.

      - `amount: string`

        Cost amount in lowest currency units (e.g. cents) as a decimal string. For example, `"123.45"` in `"USD"` represents `$1.23`.

      - `context_window: BetaAnalyticsContextWindow or null`

        Input context window used. `null` if not grouping by description or for non-token costs.

        - `"0-200k"`

        - `"200k-1M"`

      - `cost_type: "code_execution" or "session_usage" or "tokens" or "web_search" or null`

        Type of cost. `null` if not grouping by description.

        - `"code_execution"`

        - `"session_usage"`

        - `"tokens"`

        - `"web_search"`

      - `currency: string`

        Currency code for the cost amount. Currently always `"USD"`.

      - `description: string or null`

        Description of the cost item. `null` if not grouping by description.

      - `inference_geo: BetaAnalyticsInferenceGeoFilter or null`

        Inference geo used matching requests' `inference_geo` parameter if set, otherwise the workspace's `default_inference_geo`.
        For models that do not support specifying `inference_geo` the value is `"not_available"`. Always `null` if not grouping by inference geo.

        - `"global"`

        - `"not_available"`

        - `"us"`

      - `model: string or null`

        Model name used. `null` if not grouping by description, for non-token costs, or for token costs with no model ID.

      - `service_tier: "batch" or "standard" or null`

        Service tier used. `null` if not grouping by description or for non-token costs.

        - `"batch"`

        - `"standard"`

      - `speed: "standard" or "fast" or null`

        Speed used. `null` if not grouping by description, or for non-token costs.

        - `"standard"`

        - `"fast"`

      - `token_type: BetaAnalyticsTokenType or null`

        Type of token. `null` if not grouping by description or for non-token costs.

        - `"cache_creation.ephemeral_1h_input_tokens"`

        - `"cache_creation.ephemeral_5m_input_tokens"`

        - `"cache_read_input_tokens"`

        - `"output_tokens"`

        - `"uncached_input_tokens"`

      - `workspace_id: string or null`

        ID of the Workspace this cost is associated with. `null` if not grouping by workspace or for the default workspace.

    - `starting_at: string`

      Start of the time bucket (inclusive) in RFC 3339 format.

      format: date-time

  - `has_more: boolean`

    Indicates if there are more results.

  - `next_page: string or null`

    Opaque cursor for the next page, or `null` when `has_more` is false. Pass it as the `page` parameter in the next request.

#### Errors

Any method can also return the general [HTTP errors](https://platform.claude.com/docs/en/api/errors?sdk=http).

Each code below is the value of `error.details.error_code` in the response body.

- `report_page_too_large` (HTTP status 400)

  The requested page of the report has more usage than one page can hold. Send a lower `limit` and page through the rest.

- `too_many_report_groups` (HTTP status 400)

  A day in the report has usage in more groups than the report can return. The error message names the endpoint to use instead.

#### Example

```bash
curl -G https://api.anthropic.com/v1/organizations/cost_report \
    -H 'anthropic-version: 2026-10-21' \
    -H "Authorization: Bearer $ANTHROPIC_API_KEY" \
    -d 'starting_at=2024-10-30T23:58:27.427722Z'
```

##### Response (200)

```json
{
  "data": [
    {
      "ending_at": "2025-08-02T00:00:00Z",
      "results": [
        {
          "amount": "123.78912",
          "context_window": "0-200k",
          "cost_type": "tokens",
          "currency": "USD",
          "description": "Claude Opus 5.5 Usage - Input Tokens",
          "inference_geo": "global",
          "model": "claude-opus-5-5",
          "service_tier": "standard",
          "speed": "standard",
          "token_type": "cache_creation.ephemeral_1h_input_tokens",
          "workspace_id": "wrkspc_01AbCdEfGhJkLmNpQrStUvWx"
        }
      ],
      "starting_at": "2025-08-01T00:00:00Z"
    }
  ],
  "has_more": true,
  "next_page": "page_MjAyNS0wNS0xNFQwMDowMDowMFo="
}
```

## Organization › MCP Tunnels

### List Tunnels

**GET** `/v1/organizations/tunnels`

**Deprecated**

**Deprecated.** This Admin API endpoint is superseded by `/v1/tunnels` on the Claude API and will be removed after a migration window. New integrations should use [`/v1/tunnels`](https://platform.claude.com/docs/en/api/beta/tunnels?sdk=http) with the `anthropic-beta: mcp-tunnels-2026-06-22` header and a WIF token carrying the `workspace:manage_tunnels` scope. Existing integrations continue to work with the `mcp-tunnels-2026-05-19` header and `org:manage_tunnels` scope during the migration window.

List the organization's tunnels.

Results span the caller's organization, ordered by creation time
(newest first). Use `workspace_id` to filter to a single workspace;
archived tunnels are excluded unless `include_archived` is set.

#### Query parameters

- `include_archived: optional boolean`

  Include archived tunnels in the results. Archived tunnels are excluded by
  default.

  default: false

- `limit: optional number`

  Maximum number of tunnels to return in a single page.

  default: 20, minimum: 1, maximum: 1000

- `page: optional string`

  Opaque pagination cursor from a previous response's `next_page`. Omit to
  fetch the first page.

- `workspace_id: optional string`

  Return only tunnels in this Workspace. Accepts a `wrkspc_`-prefixed
  Workspace ID; omit to list tunnels across all Workspaces.

#### Headers

- `"anthropic-version": optional string`

  The version of the Claude API you want to use.

  Read more about versioning and our version history [here](https://platform.claude.com/docs/en/api/versioning?sdk=http).

- `"anthropic-beta": array of AnthropicBeta`

  This endpoint is in beta: requests must send `mcp-tunnels-2026-05-19` in this header.

  - `string`

  - `"computer-use-2024-10-22"`

  - `"computer-use-2025-01-24"`

  - `"output-128k-2025-02-19"`

  - `"mcp-client-2025-04-04"`

  - `"mcp-client-2025-11-20"`

  - `"dev-full-thinking-2025-05-14"`

  - `"interleaved-thinking-2025-05-14"`

  - `"code-execution-2025-05-22"`

  - `"context-1m-2025-08-07"`

  - `"context-management-2025-06-27"`

  - `"model-context-window-exceeded-2025-08-26"`

  - `"fast-mode-2026-02-01"`

  - `"output-300k-2026-03-24"`

  - `"user-profiles-2026-03-24"`

  - `"user-profiles-2026-08-18"`

  - `"user-profiles-2026-09-04"`

  - `"advisor-tool-2026-03-01"`

  - `"managed-agents-2026-04-01"`

  - `"dreaming-2026-04-21"`

  - `"thinking-token-count-2026-05-13"`

  - `"server-side-fallback-2026-06-01"`

  - `"server-side-fallback-2026-07-01"`

  - `"fallback-credit-2026-06-01"`

  - `"fallback-credit-2026-07-01"`

  - `"agent-memory-2026-07-22"`

  - `"mid-conversation-tool-changes-2026-07-01"`

  - `"compact-2026-01-12"`

  - `"computer-use-2025-11-24"`

  - `"mcp-tunnels-2026-06-22"`

  - `"structured-outputs-2025-11-13"`

  - `"task-budgets-2026-03-13"`

  - `"thinking-display-updates-2026-08-18"`

  - `"mid-conversation-output-config-2026-07-01"`

  - `"thinking-binding-controls-2026-08-01"`

  - `"mid-conversation-system-clear-at-2026-08-21"`

  - `"compact-2026-09-04"`

  - `"inline-tools-2026-09-15"`

  - `"mcp-client-2026-09-15"`

  - `"ce-plugins-2026-09-01"`

  - `"spend-limit-reads-2026-09-26"`

  - `"telemetry-destinations-2026-08-11"`

  - `"webhooks-2026-10-07"`

  - `"admin-user-sign-out-2026-10-08"`

  - `"message-threads-2026-08-12"`

  - `"analytics-usage-cost-2026-08-24"`

  - `"experimental-claude-tag-2026-10-21"`

  - `"admin-ip-allowlist-2026-10-22"`

  - `"ce-claude-code-managed-settings-2026-10-06"`

  - `"ce-connectors-2026-09-16"`

  - `"ce-project-tags-2026-10-09"`

  - `"efs-2026-10-01"`

  - `"google-managed-data-controls-2026-09-01"`

  - `"mcp-client-2026-11-21"`

  - `"platform-efs-attestation-2026-11-05"`

  - `"resumption-2026-10-08"`

  - `"thinking-display-titles-2026-12-01"`

  - `"user-profiles-billing-2026-10-01"`

#### Returns

- `data: array of BetaOrganizationTunnel`

  - `type: "tunnel"`

    Object type. Always `tunnel` for Tunnels.

    default: tunnel

  - `id: string`

    ID of the Tunnel.

  - `archived_at: string or null`

    RFC 3339 datetime string indicating when the Tunnel was archived, or
    `null` if it is not archived.

    format: date-time

  - `created_at: string`

    RFC 3339 datetime string indicating when the Tunnel was created.

    format: date-time

  - `display_name: string or null`

    Human-readable name for the Tunnel (1–255 characters), or `null` if unset or
    withheld.

  - `domain: string`

    Anthropic-assigned hostname for the Tunnel. MCP server URLs whose host is a
    subdomain of this value are routed through the Tunnel. Globally unique and
    never reused, even after the Tunnel is archived.

  - `workspace_id: string or null`

    ID of the Workspace this Tunnel belongs to. May be `null` for a Tunnel in
    the default Workspace. A Tunnel never moves to another Workspace.

- `next_page: string or null`

  Opaque cursor for the next page, or `null` if there are no more results.

#### Errors

Any method can also return the general [HTTP errors](https://platform.claude.com/docs/en/api/errors?sdk=http).

Each code below is the value of `error.details.error_code` in the response body.

- `sandbox_egress_restricted` (HTTP status 403)

  The request came from a Claude sandbox with restricted network access, which is not allowed to make this request. Send it from outside the sandbox, or from a sandbox with unrestricted network access.

#### Example

```bash
curl https://api.anthropic.com/v1/organizations/tunnels \
    -H 'anthropic-version: 2026-10-21' \
    -H 'anthropic-beta: mcp-tunnels-2026-05-19' \
    -H "Authorization: Bearer $ANTHROPIC_API_KEY"
```

##### Response (200)

```json
{
  "data": [
    {
      "id": "tnl_01Hx9Kp2RtQvMn3sWbYdLcF8",
      "archived_at": "2024-11-01T23:59:27.427722Z",
      "created_at": "2024-10-30T23:58:27.427722Z",
      "display_name": "Production",
      "domain": "a1b2c3d4.tunnel.anthropic.com",
      "type": "tunnel",
      "workspace_id": "wrkspc_01AbCdEfGhJkLmNpQrStUvWx"
    }
  ],
  "next_page": "page_MjAyNS0wNS0xNFQwMDowMDowMFo="
}
```

### Get Tunnel

**GET** `/v1/organizations/tunnels/{tunnel_id}`

**Deprecated**

**Deprecated.** This Admin API endpoint is superseded by `/v1/tunnels` on the Claude API and will be removed after a migration window. New integrations should use [`/v1/tunnels`](https://platform.claude.com/docs/en/api/beta/tunnels?sdk=http) with the `anthropic-beta: mcp-tunnels-2026-06-22` header and a WIF token carrying the `workspace:manage_tunnels` scope. Existing integrations continue to work with the `mcp-tunnels-2026-05-19` header and `org:manage_tunnels` scope during the migration window.

Retrieve a single tunnel in the caller's organization by ID.

#### Path parameters

- `tunnel_id: string`

  ID of the Tunnel.

#### Headers

- `"anthropic-version": optional string`

  The version of the Claude API you want to use.

  Read more about versioning and our version history [here](https://platform.claude.com/docs/en/api/versioning?sdk=http).

- `"anthropic-beta": array of AnthropicBeta`

  This endpoint is in beta: requests must send `mcp-tunnels-2026-05-19` in this header.

  - `string`

  - `"computer-use-2024-10-22"`

  - `"computer-use-2025-01-24"`

  - `"output-128k-2025-02-19"`

  - `"mcp-client-2025-04-04"`

  - `"mcp-client-2025-11-20"`

  - `"dev-full-thinking-2025-05-14"`

  - `"interleaved-thinking-2025-05-14"`

  - `"code-execution-2025-05-22"`

  - `"context-1m-2025-08-07"`

  - `"context-management-2025-06-27"`

  - `"model-context-window-exceeded-2025-08-26"`

  - `"fast-mode-2026-02-01"`

  - `"output-300k-2026-03-24"`

  - `"user-profiles-2026-03-24"`

  - `"user-profiles-2026-08-18"`

  - `"user-profiles-2026-09-04"`

  - `"advisor-tool-2026-03-01"`

  - `"managed-agents-2026-04-01"`

  - `"dreaming-2026-04-21"`

  - `"thinking-token-count-2026-05-13"`

  - `"server-side-fallback-2026-06-01"`

  - `"server-side-fallback-2026-07-01"`

  - `"fallback-credit-2026-06-01"`

  - `"fallback-credit-2026-07-01"`

  - `"agent-memory-2026-07-22"`

  - `"mid-conversation-tool-changes-2026-07-01"`

  - `"compact-2026-01-12"`

  - `"computer-use-2025-11-24"`

  - `"mcp-tunnels-2026-06-22"`

  - `"structured-outputs-2025-11-13"`

  - `"task-budgets-2026-03-13"`

  - `"thinking-display-updates-2026-08-18"`

  - `"mid-conversation-output-config-2026-07-01"`

  - `"thinking-binding-controls-2026-08-01"`

  - `"mid-conversation-system-clear-at-2026-08-21"`

  - `"compact-2026-09-04"`

  - `"inline-tools-2026-09-15"`

  - `"mcp-client-2026-09-15"`

  - `"ce-plugins-2026-09-01"`

  - `"spend-limit-reads-2026-09-26"`

  - `"telemetry-destinations-2026-08-11"`

  - `"webhooks-2026-10-07"`

  - `"admin-user-sign-out-2026-10-08"`

  - `"message-threads-2026-08-12"`

  - `"analytics-usage-cost-2026-08-24"`

  - `"experimental-claude-tag-2026-10-21"`

  - `"admin-ip-allowlist-2026-10-22"`

  - `"ce-claude-code-managed-settings-2026-10-06"`

  - `"ce-connectors-2026-09-16"`

  - `"ce-project-tags-2026-10-09"`

  - `"efs-2026-10-01"`

  - `"google-managed-data-controls-2026-09-01"`

  - `"mcp-client-2026-11-21"`

  - `"platform-efs-attestation-2026-11-05"`

  - `"resumption-2026-10-08"`

  - `"thinking-display-titles-2026-12-01"`

  - `"user-profiles-billing-2026-10-01"`

#### Returns

- `BetaOrganizationTunnel object`

  - `type: "tunnel"`

    Object type. Always `tunnel` for Tunnels.

    default: tunnel

  - `id: string`

    ID of the Tunnel.

  - `archived_at: string or null`

    RFC 3339 datetime string indicating when the Tunnel was archived, or
    `null` if it is not archived.

    format: date-time

  - `created_at: string`

    RFC 3339 datetime string indicating when the Tunnel was created.

    format: date-time

  - `display_name: string or null`

    Human-readable name for the Tunnel (1–255 characters), or `null` if unset or
    withheld.

  - `domain: string`

    Anthropic-assigned hostname for the Tunnel. MCP server URLs whose host is a
    subdomain of this value are routed through the Tunnel. Globally unique and
    never reused, even after the Tunnel is archived.

  - `workspace_id: string or null`

    ID of the Workspace this Tunnel belongs to. May be `null` for a Tunnel in
    the default Workspace. A Tunnel never moves to another Workspace.

#### Errors

Any method can also return the general [HTTP errors](https://platform.claude.com/docs/en/api/errors?sdk=http).

Each code below is the value of `error.details.error_code` in the response body.

- `sandbox_egress_restricted` (HTTP status 403)

  The request came from a Claude sandbox with restricted network access, which is not allowed to make this request. Send it from outside the sandbox, or from a sandbox with unrestricted network access.

#### Example

```bash
curl https://api.anthropic.com/v1/organizations/tunnels/$TUNNEL_ID \
    -H 'anthropic-version: 2026-10-21' \
    -H 'anthropic-beta: mcp-tunnels-2026-05-19' \
    -H "Authorization: Bearer $ANTHROPIC_API_KEY"
```

##### Response (200)

```json
{
  "id": "tnl_01Hx9Kp2RtQvMn3sWbYdLcF8",
  "archived_at": "2024-11-01T23:59:27.427722Z",
  "created_at": "2024-10-30T23:58:27.427722Z",
  "display_name": "Production",
  "domain": "a1b2c3d4.tunnel.anthropic.com",
  "type": "tunnel",
  "workspace_id": "wrkspc_01AbCdEfGhJkLmNpQrStUvWx"
}
```

### Archive Tunnel

**POST** `/v1/organizations/tunnels/{tunnel_id}/archive`

**Deprecated**

**Deprecated.** This Admin API endpoint is superseded by `/v1/tunnels` on the Claude API and will be removed after a migration window. New integrations should use [`/v1/tunnels`](https://platform.claude.com/docs/en/api/beta/tunnels?sdk=http) with the `anthropic-beta: mcp-tunnels-2026-06-22` header and a WIF token carrying the `workspace:manage_tunnels` scope. Existing integrations continue to work with the `mcp-tunnels-2026-05-19` header and `org:manage_tunnels` scope during the migration window.

Archive a tunnel. Archival is irreversible.

Every non-archived certificate on the tunnel is archived in the same
operation, the hostname is retired and never re-allocated, and the
tunnel token is invalidated. Retrying against an already-archived
tunnel changes nothing and returns the tunnel.

#### Path parameters

- `tunnel_id: string`

  ID of the Tunnel.

#### Headers

- `"anthropic-version": optional string`

  The version of the Claude API you want to use.

  Read more about versioning and our version history [here](https://platform.claude.com/docs/en/api/versioning?sdk=http).

- `"anthropic-beta": array of AnthropicBeta`

  This endpoint is in beta: requests must send `mcp-tunnels-2026-05-19` in this header.

  - `string`

  - `"computer-use-2024-10-22"`

  - `"computer-use-2025-01-24"`

  - `"output-128k-2025-02-19"`

  - `"mcp-client-2025-04-04"`

  - `"mcp-client-2025-11-20"`

  - `"dev-full-thinking-2025-05-14"`

  - `"interleaved-thinking-2025-05-14"`

  - `"code-execution-2025-05-22"`

  - `"context-1m-2025-08-07"`

  - `"context-management-2025-06-27"`

  - `"model-context-window-exceeded-2025-08-26"`

  - `"fast-mode-2026-02-01"`

  - `"output-300k-2026-03-24"`

  - `"user-profiles-2026-03-24"`

  - `"user-profiles-2026-08-18"`

  - `"user-profiles-2026-09-04"`

  - `"advisor-tool-2026-03-01"`

  - `"managed-agents-2026-04-01"`

  - `"dreaming-2026-04-21"`

  - `"thinking-token-count-2026-05-13"`

  - `"server-side-fallback-2026-06-01"`

  - `"server-side-fallback-2026-07-01"`

  - `"fallback-credit-2026-06-01"`

  - `"fallback-credit-2026-07-01"`

  - `"agent-memory-2026-07-22"`

  - `"mid-conversation-tool-changes-2026-07-01"`

  - `"compact-2026-01-12"`

  - `"computer-use-2025-11-24"`

  - `"mcp-tunnels-2026-06-22"`

  - `"structured-outputs-2025-11-13"`

  - `"task-budgets-2026-03-13"`

  - `"thinking-display-updates-2026-08-18"`

  - `"mid-conversation-output-config-2026-07-01"`

  - `"thinking-binding-controls-2026-08-01"`

  - `"mid-conversation-system-clear-at-2026-08-21"`

  - `"compact-2026-09-04"`

  - `"inline-tools-2026-09-15"`

  - `"mcp-client-2026-09-15"`

  - `"ce-plugins-2026-09-01"`

  - `"spend-limit-reads-2026-09-26"`

  - `"telemetry-destinations-2026-08-11"`

  - `"webhooks-2026-10-07"`

  - `"admin-user-sign-out-2026-10-08"`

  - `"message-threads-2026-08-12"`

  - `"analytics-usage-cost-2026-08-24"`

  - `"experimental-claude-tag-2026-10-21"`

  - `"admin-ip-allowlist-2026-10-22"`

  - `"ce-claude-code-managed-settings-2026-10-06"`

  - `"ce-connectors-2026-09-16"`

  - `"ce-project-tags-2026-10-09"`

  - `"efs-2026-10-01"`

  - `"google-managed-data-controls-2026-09-01"`

  - `"mcp-client-2026-11-21"`

  - `"platform-efs-attestation-2026-11-05"`

  - `"resumption-2026-10-08"`

  - `"thinking-display-titles-2026-12-01"`

  - `"user-profiles-billing-2026-10-01"`

#### Returns

- `BetaOrganizationTunnel object`

  - `type: "tunnel"`

    Object type. Always `tunnel` for Tunnels.

    default: tunnel

  - `id: string`

    ID of the Tunnel.

  - `archived_at: string or null`

    RFC 3339 datetime string indicating when the Tunnel was archived, or
    `null` if it is not archived.

    format: date-time

  - `created_at: string`

    RFC 3339 datetime string indicating when the Tunnel was created.

    format: date-time

  - `display_name: string or null`

    Human-readable name for the Tunnel (1–255 characters), or `null` if unset or
    withheld.

  - `domain: string`

    Anthropic-assigned hostname for the Tunnel. MCP server URLs whose host is a
    subdomain of this value are routed through the Tunnel. Globally unique and
    never reused, even after the Tunnel is archived.

  - `workspace_id: string or null`

    ID of the Workspace this Tunnel belongs to. May be `null` for a Tunnel in
    the default Workspace. A Tunnel never moves to another Workspace.

#### Errors

Any method can also return the general [HTTP errors](https://platform.claude.com/docs/en/api/errors?sdk=http).

Each code below is the value of `error.details.error_code` in the response body.

- `sandbox_egress_restricted` (HTTP status 403)

  The request came from a Claude sandbox with restricted network access, which is not allowed to make this request. Send it from outside the sandbox, or from a sandbox with unrestricted network access.

#### Example

```bash
curl https://api.anthropic.com/v1/organizations/tunnels/$TUNNEL_ID/archive \
    -X POST \
    -H 'Content-Length: 0' \
    -H 'anthropic-version: 2026-10-21' \
    -H 'anthropic-beta: mcp-tunnels-2026-05-19' \
    -H "Authorization: Bearer $ANTHROPIC_API_KEY"
```

##### Response (200)

```json
{
  "id": "tnl_01Hx9Kp2RtQvMn3sWbYdLcF8",
  "archived_at": "2024-11-01T23:59:27.427722Z",
  "created_at": "2024-10-30T23:58:27.427722Z",
  "display_name": "Production",
  "domain": "a1b2c3d4.tunnel.anthropic.com",
  "type": "tunnel",
  "workspace_id": "wrkspc_01AbCdEfGhJkLmNpQrStUvWx"
}
```

### Reveal Tunnel Token

**POST** `/v1/organizations/tunnels/{tunnel_id}/reveal_token`

**Deprecated**

**Deprecated.** This Admin API endpoint is superseded by `/v1/tunnels` on the Claude API and will be removed after a migration window. New integrations should use [`/v1/tunnels`](https://platform.claude.com/docs/en/api/beta/tunnels?sdk=http) with the `anthropic-beta: mcp-tunnels-2026-06-22` header and a WIF token carrying the `workspace:manage_tunnels` scope. Existing integrations continue to work with the `mcp-tunnels-2026-05-19` header and `org:manage_tunnels` scope during the migration window.

Return the tunnel's current connection token.

The value is fetched live on each call; Anthropic does not store it.
Repeated calls return the same value until the token is rotated.
Exposed as `POST` so the token does not appear in intermediary
access logs.

#### Path parameters

- `tunnel_id: string`

  ID of the Tunnel.

#### Headers

- `"anthropic-version": optional string`

  The version of the Claude API you want to use.

  Read more about versioning and our version history [here](https://platform.claude.com/docs/en/api/versioning?sdk=http).

- `"anthropic-beta": array of AnthropicBeta`

  This endpoint is in beta: requests must send `mcp-tunnels-2026-05-19` in this header.

  - `string`

  - `"computer-use-2024-10-22"`

  - `"computer-use-2025-01-24"`

  - `"output-128k-2025-02-19"`

  - `"mcp-client-2025-04-04"`

  - `"mcp-client-2025-11-20"`

  - `"dev-full-thinking-2025-05-14"`

  - `"interleaved-thinking-2025-05-14"`

  - `"code-execution-2025-05-22"`

  - `"context-1m-2025-08-07"`

  - `"context-management-2025-06-27"`

  - `"model-context-window-exceeded-2025-08-26"`

  - `"fast-mode-2026-02-01"`

  - `"output-300k-2026-03-24"`

  - `"user-profiles-2026-03-24"`

  - `"user-profiles-2026-08-18"`

  - `"user-profiles-2026-09-04"`

  - `"advisor-tool-2026-03-01"`

  - `"managed-agents-2026-04-01"`

  - `"dreaming-2026-04-21"`

  - `"thinking-token-count-2026-05-13"`

  - `"server-side-fallback-2026-06-01"`

  - `"server-side-fallback-2026-07-01"`

  - `"fallback-credit-2026-06-01"`

  - `"fallback-credit-2026-07-01"`

  - `"agent-memory-2026-07-22"`

  - `"mid-conversation-tool-changes-2026-07-01"`

  - `"compact-2026-01-12"`

  - `"computer-use-2025-11-24"`

  - `"mcp-tunnels-2026-06-22"`

  - `"structured-outputs-2025-11-13"`

  - `"task-budgets-2026-03-13"`

  - `"thinking-display-updates-2026-08-18"`

  - `"mid-conversation-output-config-2026-07-01"`

  - `"thinking-binding-controls-2026-08-01"`

  - `"mid-conversation-system-clear-at-2026-08-21"`

  - `"compact-2026-09-04"`

  - `"inline-tools-2026-09-15"`

  - `"mcp-client-2026-09-15"`

  - `"ce-plugins-2026-09-01"`

  - `"spend-limit-reads-2026-09-26"`

  - `"telemetry-destinations-2026-08-11"`

  - `"webhooks-2026-10-07"`

  - `"admin-user-sign-out-2026-10-08"`

  - `"message-threads-2026-08-12"`

  - `"analytics-usage-cost-2026-08-24"`

  - `"experimental-claude-tag-2026-10-21"`

  - `"admin-ip-allowlist-2026-10-22"`

  - `"ce-claude-code-managed-settings-2026-10-06"`

  - `"ce-connectors-2026-09-16"`

  - `"ce-project-tags-2026-10-09"`

  - `"efs-2026-10-01"`

  - `"google-managed-data-controls-2026-09-01"`

  - `"mcp-client-2026-11-21"`

  - `"platform-efs-attestation-2026-11-05"`

  - `"resumption-2026-10-08"`

  - `"thinking-display-titles-2026-12-01"`

  - `"user-profiles-billing-2026-10-01"`

#### Returns

- `BetaOrganizationTunnelToken object`

  - `type: "tunnel_token"`

    Object type. Always `tunnel_token` for Tunnel Tokens.

    default: tunnel_token

  - `id: string`

    Stable identifier for the current token value. Changes when the token is
    rotated.

  - `tunnel_token: string`

    The tunnel's connection token.

#### Errors

Any method can also return the general [HTTP errors](https://platform.claude.com/docs/en/api/errors?sdk=http).

Each code below is the value of `error.details.error_code` in the response body.

- `sandbox_egress_restricted` (HTTP status 403)

  The request came from a Claude sandbox with restricted network access, which is not allowed to make this request. Send it from outside the sandbox, or from a sandbox with unrestricted network access.

#### Example

```bash
curl https://api.anthropic.com/v1/organizations/tunnels/$TUNNEL_ID/reveal_token \
    -X POST \
    -H 'Content-Length: 0' \
    -H 'anthropic-version: 2026-10-21' \
    -H 'anthropic-beta: mcp-tunnels-2026-05-19' \
    -H "Authorization: Bearer $ANTHROPIC_API_KEY"
```

##### Response (200)

```json
{
  "id": "ttkn_bb97000eaec162831399ca9b6684a4fdf5be49ace5683057b017aab5c87e19e0",
  "tunnel_token": "eyJhIjoiRVhBTVBMRSIsInQiOiJFWEFNUExFIiwicyI6IkVYQU1QTEUifQ==",
  "type": "tunnel_token"
}
```

### Rotate Tunnel Token

**POST** `/v1/organizations/tunnels/{tunnel_id}/rotate_token`

**Deprecated**

**Deprecated.** This Admin API endpoint is superseded by `/v1/tunnels` on the Claude API and will be removed after a migration window. New integrations should use [`/v1/tunnels`](https://platform.claude.com/docs/en/api/beta/tunnels?sdk=http) with the `anthropic-beta: mcp-tunnels-2026-06-22` header and a WIF token carrying the `workspace:manage_tunnels` scope. Existing integrations continue to work with the `mcp-tunnels-2026-05-19` header and `org:manage_tunnels` scope during the migration window.

Invalidate the tunnel's current token for new connections and return a fresh value.

Established connections are not severed by rotation; a connector
restarted after rotation must use the new value. An optional
`reason` is captured for operational context.

#### Path parameters

- `tunnel_id: string`

  ID of the Tunnel.

#### Headers

- `"anthropic-version": optional string`

  The version of the Claude API you want to use.

  Read more about versioning and our version history [here](https://platform.claude.com/docs/en/api/versioning?sdk=http).

- `"anthropic-beta": array of AnthropicBeta`

  This endpoint is in beta: requests must send `mcp-tunnels-2026-05-19` in this header.

  - `string`

  - `"computer-use-2024-10-22"`

  - `"computer-use-2025-01-24"`

  - `"output-128k-2025-02-19"`

  - `"mcp-client-2025-04-04"`

  - `"mcp-client-2025-11-20"`

  - `"dev-full-thinking-2025-05-14"`

  - `"interleaved-thinking-2025-05-14"`

  - `"code-execution-2025-05-22"`

  - `"context-1m-2025-08-07"`

  - `"context-management-2025-06-27"`

  - `"model-context-window-exceeded-2025-08-26"`

  - `"fast-mode-2026-02-01"`

  - `"output-300k-2026-03-24"`

  - `"user-profiles-2026-03-24"`

  - `"user-profiles-2026-08-18"`

  - `"user-profiles-2026-09-04"`

  - `"advisor-tool-2026-03-01"`

  - `"managed-agents-2026-04-01"`

  - `"dreaming-2026-04-21"`

  - `"thinking-token-count-2026-05-13"`

  - `"server-side-fallback-2026-06-01"`

  - `"server-side-fallback-2026-07-01"`

  - `"fallback-credit-2026-06-01"`

  - `"fallback-credit-2026-07-01"`

  - `"agent-memory-2026-07-22"`

  - `"mid-conversation-tool-changes-2026-07-01"`

  - `"compact-2026-01-12"`

  - `"computer-use-2025-11-24"`

  - `"mcp-tunnels-2026-06-22"`

  - `"structured-outputs-2025-11-13"`

  - `"task-budgets-2026-03-13"`

  - `"thinking-display-updates-2026-08-18"`

  - `"mid-conversation-output-config-2026-07-01"`

  - `"thinking-binding-controls-2026-08-01"`

  - `"mid-conversation-system-clear-at-2026-08-21"`

  - `"compact-2026-09-04"`

  - `"inline-tools-2026-09-15"`

  - `"mcp-client-2026-09-15"`

  - `"ce-plugins-2026-09-01"`

  - `"spend-limit-reads-2026-09-26"`

  - `"telemetry-destinations-2026-08-11"`

  - `"webhooks-2026-10-07"`

  - `"admin-user-sign-out-2026-10-08"`

  - `"message-threads-2026-08-12"`

  - `"analytics-usage-cost-2026-08-24"`

  - `"experimental-claude-tag-2026-10-21"`

  - `"admin-ip-allowlist-2026-10-22"`

  - `"ce-claude-code-managed-settings-2026-10-06"`

  - `"ce-connectors-2026-09-16"`

  - `"ce-project-tags-2026-10-09"`

  - `"efs-2026-10-01"`

  - `"google-managed-data-controls-2026-09-01"`

  - `"mcp-client-2026-11-21"`

  - `"platform-efs-attestation-2026-11-05"`

  - `"resumption-2026-10-08"`

  - `"thinking-display-titles-2026-12-01"`

  - `"user-profiles-billing-2026-10-01"`

#### Body parameters

- `reason: optional string or null`

  Optional free-text reason for the rotation, recorded for audit.

  maxLength: 1024

#### Returns

- `BetaOrganizationTunnelToken object`

  - `type: "tunnel_token"`

    Object type. Always `tunnel_token` for Tunnel Tokens.

    default: tunnel_token

  - `id: string`

    Stable identifier for the current token value. Changes when the token is
    rotated.

  - `tunnel_token: string`

    The tunnel's connection token.

#### Errors

Any method can also return the general [HTTP errors](https://platform.claude.com/docs/en/api/errors?sdk=http).

Each code below is the value of `error.details.error_code` in the response body.

- `sandbox_egress_restricted` (HTTP status 403)

  The request came from a Claude sandbox with restricted network access, which is not allowed to make this request. Send it from outside the sandbox, or from a sandbox with unrestricted network access.

#### Example

```bash
curl https://api.anthropic.com/v1/organizations/tunnels/$TUNNEL_ID/rotate_token \
    -X POST \
    -H 'anthropic-version: 2026-10-21' \
    -H 'anthropic-beta: mcp-tunnels-2026-05-19' \
    -H "Authorization: Bearer $ANTHROPIC_API_KEY"
```

##### Response (200)

```json
{
  "id": "ttkn_bb97000eaec162831399ca9b6684a4fdf5be49ace5683057b017aab5c87e19e0",
  "tunnel_token": "eyJhIjoiRVhBTVBMRSIsInQiOiJFWEFNUExFIiwicyI6IkVYQU1QTEUifQ==",
  "type": "tunnel_token"
}
```

## Organization › MCP Tunnels › Tunnel Certificates

### Create Tunnel Certificate

**POST** `/v1/organizations/tunnels/{tunnel_id}/certificates`

**Deprecated**

**Deprecated.** This Admin API endpoint is superseded by `/v1/tunnels` on the Claude API and will be removed after a migration window. New integrations should use [`/v1/tunnels`](https://platform.claude.com/docs/en/api/beta/tunnels?sdk=http) with the `anthropic-beta: mcp-tunnels-2026-06-22` header and a WIF token carrying the `workspace:manage_tunnels` scope. Existing integrations continue to work with the `mcp-tunnels-2026-05-19` header and `org:manage_tunnels` scope during the migration window.

Register a public CA certificate for the tunnel.

Anthropic verifies the gateway's server certificate against this CA
when it terminates the inner TLS session. The PEM body must contain
exactly one X.509 certificate and no private-key material. A tunnel
holds at most two non-archived certificates.

#### Path parameters

- `tunnel_id: string`

  ID of the Tunnel.

#### Headers

- `"anthropic-version": optional string`

  The version of the Claude API you want to use.

  Read more about versioning and our version history [here](https://platform.claude.com/docs/en/api/versioning?sdk=http).

- `"anthropic-beta": array of AnthropicBeta`

  This endpoint is in beta: requests must send `mcp-tunnels-2026-05-19` in this header.

  - `string`

  - `"computer-use-2024-10-22"`

  - `"computer-use-2025-01-24"`

  - `"output-128k-2025-02-19"`

  - `"mcp-client-2025-04-04"`

  - `"mcp-client-2025-11-20"`

  - `"dev-full-thinking-2025-05-14"`

  - `"interleaved-thinking-2025-05-14"`

  - `"code-execution-2025-05-22"`

  - `"context-1m-2025-08-07"`

  - `"context-management-2025-06-27"`

  - `"model-context-window-exceeded-2025-08-26"`

  - `"fast-mode-2026-02-01"`

  - `"output-300k-2026-03-24"`

  - `"user-profiles-2026-03-24"`

  - `"user-profiles-2026-08-18"`

  - `"user-profiles-2026-09-04"`

  - `"advisor-tool-2026-03-01"`

  - `"managed-agents-2026-04-01"`

  - `"dreaming-2026-04-21"`

  - `"thinking-token-count-2026-05-13"`

  - `"server-side-fallback-2026-06-01"`

  - `"server-side-fallback-2026-07-01"`

  - `"fallback-credit-2026-06-01"`

  - `"fallback-credit-2026-07-01"`

  - `"agent-memory-2026-07-22"`

  - `"mid-conversation-tool-changes-2026-07-01"`

  - `"compact-2026-01-12"`

  - `"computer-use-2025-11-24"`

  - `"mcp-tunnels-2026-06-22"`

  - `"structured-outputs-2025-11-13"`

  - `"task-budgets-2026-03-13"`

  - `"thinking-display-updates-2026-08-18"`

  - `"mid-conversation-output-config-2026-07-01"`

  - `"thinking-binding-controls-2026-08-01"`

  - `"mid-conversation-system-clear-at-2026-08-21"`

  - `"compact-2026-09-04"`

  - `"inline-tools-2026-09-15"`

  - `"mcp-client-2026-09-15"`

  - `"ce-plugins-2026-09-01"`

  - `"spend-limit-reads-2026-09-26"`

  - `"telemetry-destinations-2026-08-11"`

  - `"webhooks-2026-10-07"`

  - `"admin-user-sign-out-2026-10-08"`

  - `"message-threads-2026-08-12"`

  - `"analytics-usage-cost-2026-08-24"`

  - `"experimental-claude-tag-2026-10-21"`

  - `"admin-ip-allowlist-2026-10-22"`

  - `"ce-claude-code-managed-settings-2026-10-06"`

  - `"ce-connectors-2026-09-16"`

  - `"ce-project-tags-2026-10-09"`

  - `"efs-2026-10-01"`

  - `"google-managed-data-controls-2026-09-01"`

  - `"mcp-client-2026-11-21"`

  - `"platform-efs-attestation-2026-11-05"`

  - `"resumption-2026-10-08"`

  - `"thinking-display-titles-2026-12-01"`

  - `"user-profiles-billing-2026-10-01"`

#### Body parameters

- `ca_certificate_pem: string`

  PEM-encoded X.509 CA certificate. Must contain exactly one certificate and
  no private-key material.

  maxLength: 8192

#### Returns

- `BetaOrganizationTunnelCertificate object`

  - `type: "tunnel_certificate"`

    Object type. Always `tunnel_certificate` for Tunnel Certificates.

    default: tunnel_certificate

  - `id: string`

    ID of the Tunnel Certificate.

  - `archived_at: string or null`

    RFC 3339 datetime string indicating when the certificate was archived, or
    `null` if it is not archived.

    format: date-time

  - `created_at: string`

    RFC 3339 datetime string indicating when the certificate was registered.

    format: date-time

  - `expires_at: string or null`

    RFC 3339 datetime string indicating when the certificate expires, or
    `null` if it does not expire.

    format: date-time

  - `fingerprint: string`

    The certificate's SHA-256 fingerprint, as a lowercase hex string.

  - `tunnel_id: string`

    ID of the Tunnel this certificate is registered against.

#### Errors

Any method can also return the general [HTTP errors](https://platform.claude.com/docs/en/api/errors?sdk=http).

Each code below is the value of `error.details.error_code` in the response body.

- `sandbox_egress_restricted` (HTTP status 403)

  The request came from a Claude sandbox with restricted network access, which is not allowed to make this request. Send it from outside the sandbox, or from a sandbox with unrestricted network access.

#### Example

```bash
curl https://api.anthropic.com/v1/organizations/tunnels/$TUNNEL_ID/certificates \
    -H 'Content-Type: application/json' \
    -H 'anthropic-version: 2026-10-21' \
    -H 'anthropic-beta: mcp-tunnels-2026-05-19' \
    -H "Authorization: Bearer $ANTHROPIC_API_KEY" \
    -d '{
          "ca_certificate_pem": "-----BEGIN CERTIFICATE-----\nMIIBexampleEXAMPLEexampleEXAMPLEexampleEXAMPLEexampleEXAMPLEexa\n...illustrative placeholder, not a real certificate...\n-----END CERTIFICATE-----\n"
        }'
```

##### Response (200)

```json
{
  "id": "tcrt_01JmWq4ZxnBvR7tKpY2sLdH9",
  "archived_at": "2024-11-01T23:59:27.427722Z",
  "created_at": "2024-10-30T23:58:27.427722Z",
  "expires_at": "2024-10-30T23:58:27.427722Z",
  "fingerprint": "9f86d081884c7d659a2feaa0c55ad015a3bf4f1b2b0b822cd15d6c15b0f00a08",
  "tunnel_id": "tnl_01Hx9Kp2RtQvMn3sWbYdLcF8",
  "type": "tunnel_certificate"
}
```

### List Tunnel Certificates

**GET** `/v1/organizations/tunnels/{tunnel_id}/certificates`

**Deprecated**

**Deprecated.** This Admin API endpoint is superseded by `/v1/tunnels` on the Claude API and will be removed after a migration window. New integrations should use [`/v1/tunnels`](https://platform.claude.com/docs/en/api/beta/tunnels?sdk=http) with the `anthropic-beta: mcp-tunnels-2026-06-22` header and a WIF token carrying the `workspace:manage_tunnels` scope. Existing integrations continue to work with the `mcp-tunnels-2026-05-19` header and `org:manage_tunnels` scope during the migration window.

List the certificates registered on a tunnel.

Archived certificates are excluded unless `include_archived` is set.

#### Path parameters

- `tunnel_id: string`

  ID of the Tunnel.

#### Query parameters

- `include_archived: optional boolean`

  Include archived certificates in the results. Archived certificates are
  excluded by default.

  default: false

- `limit: optional number`

  Maximum number of certificates to return.

  default: 20, minimum: 1, maximum: 1000

- `page: optional string`

  A tunnel has at most two active certificates, so this list is not
  paginated.

#### Headers

- `"anthropic-version": optional string`

  The version of the Claude API you want to use.

  Read more about versioning and our version history [here](https://platform.claude.com/docs/en/api/versioning?sdk=http).

- `"anthropic-beta": array of AnthropicBeta`

  This endpoint is in beta: requests must send `mcp-tunnels-2026-05-19` in this header.

  - `string`

  - `"computer-use-2024-10-22"`

  - `"computer-use-2025-01-24"`

  - `"output-128k-2025-02-19"`

  - `"mcp-client-2025-04-04"`

  - `"mcp-client-2025-11-20"`

  - `"dev-full-thinking-2025-05-14"`

  - `"interleaved-thinking-2025-05-14"`

  - `"code-execution-2025-05-22"`

  - `"context-1m-2025-08-07"`

  - `"context-management-2025-06-27"`

  - `"model-context-window-exceeded-2025-08-26"`

  - `"fast-mode-2026-02-01"`

  - `"output-300k-2026-03-24"`

  - `"user-profiles-2026-03-24"`

  - `"user-profiles-2026-08-18"`

  - `"user-profiles-2026-09-04"`

  - `"advisor-tool-2026-03-01"`

  - `"managed-agents-2026-04-01"`

  - `"dreaming-2026-04-21"`

  - `"thinking-token-count-2026-05-13"`

  - `"server-side-fallback-2026-06-01"`

  - `"server-side-fallback-2026-07-01"`

  - `"fallback-credit-2026-06-01"`

  - `"fallback-credit-2026-07-01"`

  - `"agent-memory-2026-07-22"`

  - `"mid-conversation-tool-changes-2026-07-01"`

  - `"compact-2026-01-12"`

  - `"computer-use-2025-11-24"`

  - `"mcp-tunnels-2026-06-22"`

  - `"structured-outputs-2025-11-13"`

  - `"task-budgets-2026-03-13"`

  - `"thinking-display-updates-2026-08-18"`

  - `"mid-conversation-output-config-2026-07-01"`

  - `"thinking-binding-controls-2026-08-01"`

  - `"mid-conversation-system-clear-at-2026-08-21"`

  - `"compact-2026-09-04"`

  - `"inline-tools-2026-09-15"`

  - `"mcp-client-2026-09-15"`

  - `"ce-plugins-2026-09-01"`

  - `"spend-limit-reads-2026-09-26"`

  - `"telemetry-destinations-2026-08-11"`

  - `"webhooks-2026-10-07"`

  - `"admin-user-sign-out-2026-10-08"`

  - `"message-threads-2026-08-12"`

  - `"analytics-usage-cost-2026-08-24"`

  - `"experimental-claude-tag-2026-10-21"`

  - `"admin-ip-allowlist-2026-10-22"`

  - `"ce-claude-code-managed-settings-2026-10-06"`

  - `"ce-connectors-2026-09-16"`

  - `"ce-project-tags-2026-10-09"`

  - `"efs-2026-10-01"`

  - `"google-managed-data-controls-2026-09-01"`

  - `"mcp-client-2026-11-21"`

  - `"platform-efs-attestation-2026-11-05"`

  - `"resumption-2026-10-08"`

  - `"thinking-display-titles-2026-12-01"`

  - `"user-profiles-billing-2026-10-01"`

#### Returns

- `data: array of BetaOrganizationTunnelCertificate`

  - `type: "tunnel_certificate"`

    Object type. Always `tunnel_certificate` for Tunnel Certificates.

    default: tunnel_certificate

  - `id: string`

    ID of the Tunnel Certificate.

  - `archived_at: string or null`

    RFC 3339 datetime string indicating when the certificate was archived, or
    `null` if it is not archived.

    format: date-time

  - `created_at: string`

    RFC 3339 datetime string indicating when the certificate was registered.

    format: date-time

  - `expires_at: string or null`

    RFC 3339 datetime string indicating when the certificate expires, or
    `null` if it does not expire.

    format: date-time

  - `fingerprint: string`

    The certificate's SHA-256 fingerprint, as a lowercase hex string.

  - `tunnel_id: string`

    ID of the Tunnel this certificate is registered against.

- `next_page: string or null`

  Opaque cursor for the next page, or `null` if there are no more results.

#### Errors

Any method can also return the general [HTTP errors](https://platform.claude.com/docs/en/api/errors?sdk=http).

Each code below is the value of `error.details.error_code` in the response body.

- `sandbox_egress_restricted` (HTTP status 403)

  The request came from a Claude sandbox with restricted network access, which is not allowed to make this request. Send it from outside the sandbox, or from a sandbox with unrestricted network access.

#### Example

```bash
curl https://api.anthropic.com/v1/organizations/tunnels/$TUNNEL_ID/certificates \
    -H 'anthropic-version: 2026-10-21' \
    -H 'anthropic-beta: mcp-tunnels-2026-05-19' \
    -H "Authorization: Bearer $ANTHROPIC_API_KEY"
```

##### Response (200)

```json
{
  "data": [
    {
      "id": "tcrt_01JmWq4ZxnBvR7tKpY2sLdH9",
      "archived_at": "2024-11-01T23:59:27.427722Z",
      "created_at": "2024-10-30T23:58:27.427722Z",
      "expires_at": "2024-10-30T23:58:27.427722Z",
      "fingerprint": "9f86d081884c7d659a2feaa0c55ad015a3bf4f1b2b0b822cd15d6c15b0f00a08",
      "tunnel_id": "tnl_01Hx9Kp2RtQvMn3sWbYdLcF8",
      "type": "tunnel_certificate"
    }
  ],
  "next_page": "page_MjAyNS0wNS0xNFQwMDowMDowMFo="
}
```

### Get Tunnel Certificate

**GET** `/v1/organizations/tunnels/{tunnel_id}/certificates/{certificate_id}`

**Deprecated**

**Deprecated.** This Admin API endpoint is superseded by `/v1/tunnels` on the Claude API and will be removed after a migration window. New integrations should use [`/v1/tunnels`](https://platform.claude.com/docs/en/api/beta/tunnels?sdk=http) with the `anthropic-beta: mcp-tunnels-2026-06-22` header and a WIF token carrying the `workspace:manage_tunnels` scope. Existing integrations continue to work with the `mcp-tunnels-2026-05-19` header and `org:manage_tunnels` scope during the migration window.

Retrieve a single certificate registered on a tunnel by ID.

#### Path parameters

- `tunnel_id: string`

  ID of the Tunnel.

- `certificate_id: string`

  ID of the Tunnel Certificate.

#### Headers

- `"anthropic-version": optional string`

  The version of the Claude API you want to use.

  Read more about versioning and our version history [here](https://platform.claude.com/docs/en/api/versioning?sdk=http).

- `"anthropic-beta": array of AnthropicBeta`

  This endpoint is in beta: requests must send `mcp-tunnels-2026-05-19` in this header.

  - `string`

  - `"computer-use-2024-10-22"`

  - `"computer-use-2025-01-24"`

  - `"output-128k-2025-02-19"`

  - `"mcp-client-2025-04-04"`

  - `"mcp-client-2025-11-20"`

  - `"dev-full-thinking-2025-05-14"`

  - `"interleaved-thinking-2025-05-14"`

  - `"code-execution-2025-05-22"`

  - `"context-1m-2025-08-07"`

  - `"context-management-2025-06-27"`

  - `"model-context-window-exceeded-2025-08-26"`

  - `"fast-mode-2026-02-01"`

  - `"output-300k-2026-03-24"`

  - `"user-profiles-2026-03-24"`

  - `"user-profiles-2026-08-18"`

  - `"user-profiles-2026-09-04"`

  - `"advisor-tool-2026-03-01"`

  - `"managed-agents-2026-04-01"`

  - `"dreaming-2026-04-21"`

  - `"thinking-token-count-2026-05-13"`

  - `"server-side-fallback-2026-06-01"`

  - `"server-side-fallback-2026-07-01"`

  - `"fallback-credit-2026-06-01"`

  - `"fallback-credit-2026-07-01"`

  - `"agent-memory-2026-07-22"`

  - `"mid-conversation-tool-changes-2026-07-01"`

  - `"compact-2026-01-12"`

  - `"computer-use-2025-11-24"`

  - `"mcp-tunnels-2026-06-22"`

  - `"structured-outputs-2025-11-13"`

  - `"task-budgets-2026-03-13"`

  - `"thinking-display-updates-2026-08-18"`

  - `"mid-conversation-output-config-2026-07-01"`

  - `"thinking-binding-controls-2026-08-01"`

  - `"mid-conversation-system-clear-at-2026-08-21"`

  - `"compact-2026-09-04"`

  - `"inline-tools-2026-09-15"`

  - `"mcp-client-2026-09-15"`

  - `"ce-plugins-2026-09-01"`

  - `"spend-limit-reads-2026-09-26"`

  - `"telemetry-destinations-2026-08-11"`

  - `"webhooks-2026-10-07"`

  - `"admin-user-sign-out-2026-10-08"`

  - `"message-threads-2026-08-12"`

  - `"analytics-usage-cost-2026-08-24"`

  - `"experimental-claude-tag-2026-10-21"`

  - `"admin-ip-allowlist-2026-10-22"`

  - `"ce-claude-code-managed-settings-2026-10-06"`

  - `"ce-connectors-2026-09-16"`

  - `"ce-project-tags-2026-10-09"`

  - `"efs-2026-10-01"`

  - `"google-managed-data-controls-2026-09-01"`

  - `"mcp-client-2026-11-21"`

  - `"platform-efs-attestation-2026-11-05"`

  - `"resumption-2026-10-08"`

  - `"thinking-display-titles-2026-12-01"`

  - `"user-profiles-billing-2026-10-01"`

#### Returns

- `BetaOrganizationTunnelCertificate object`

  - `type: "tunnel_certificate"`

    Object type. Always `tunnel_certificate` for Tunnel Certificates.

    default: tunnel_certificate

  - `id: string`

    ID of the Tunnel Certificate.

  - `archived_at: string or null`

    RFC 3339 datetime string indicating when the certificate was archived, or
    `null` if it is not archived.

    format: date-time

  - `created_at: string`

    RFC 3339 datetime string indicating when the certificate was registered.

    format: date-time

  - `expires_at: string or null`

    RFC 3339 datetime string indicating when the certificate expires, or
    `null` if it does not expire.

    format: date-time

  - `fingerprint: string`

    The certificate's SHA-256 fingerprint, as a lowercase hex string.

  - `tunnel_id: string`

    ID of the Tunnel this certificate is registered against.

#### Errors

Any method can also return the general [HTTP errors](https://platform.claude.com/docs/en/api/errors?sdk=http).

Each code below is the value of `error.details.error_code` in the response body.

- `sandbox_egress_restricted` (HTTP status 403)

  The request came from a Claude sandbox with restricted network access, which is not allowed to make this request. Send it from outside the sandbox, or from a sandbox with unrestricted network access.

#### Example

```bash
curl https://api.anthropic.com/v1/organizations/tunnels/$TUNNEL_ID/certificates/$CERTIFICATE_ID \
    -H 'anthropic-version: 2026-10-21' \
    -H 'anthropic-beta: mcp-tunnels-2026-05-19' \
    -H "Authorization: Bearer $ANTHROPIC_API_KEY"
```

##### Response (200)

```json
{
  "id": "tcrt_01JmWq4ZxnBvR7tKpY2sLdH9",
  "archived_at": "2024-11-01T23:59:27.427722Z",
  "created_at": "2024-10-30T23:58:27.427722Z",
  "expires_at": "2024-10-30T23:58:27.427722Z",
  "fingerprint": "9f86d081884c7d659a2feaa0c55ad015a3bf4f1b2b0b822cd15d6c15b0f00a08",
  "tunnel_id": "tnl_01Hx9Kp2RtQvMn3sWbYdLcF8",
  "type": "tunnel_certificate"
}
```

### Archive Tunnel Certificate

**POST** `/v1/organizations/tunnels/{tunnel_id}/certificates/{certificate_id}/archive`

**Deprecated**

**Deprecated.** This Admin API endpoint is superseded by `/v1/tunnels` on the Claude API and will be removed after a migration window. New integrations should use [`/v1/tunnels`](https://platform.claude.com/docs/en/api/beta/tunnels?sdk=http) with the `anthropic-beta: mcp-tunnels-2026-06-22` header and a WIF token carrying the `workspace:manage_tunnels` scope. Existing integrations continue to work with the `mcp-tunnels-2026-05-19` header and `org:manage_tunnels` scope during the migration window.

Archive a certificate, removing it from the set Anthropic trusts for this tunnel.

The certificate record is retained. Archiving the last non-archived
certificate is permitted; the tunnel rejects MCP traffic until a new
certificate is added.

#### Path parameters

- `tunnel_id: string`

  ID of the Tunnel.

- `certificate_id: string`

  ID of the Tunnel Certificate.

#### Headers

- `"anthropic-version": optional string`

  The version of the Claude API you want to use.

  Read more about versioning and our version history [here](https://platform.claude.com/docs/en/api/versioning?sdk=http).

- `"anthropic-beta": array of AnthropicBeta`

  This endpoint is in beta: requests must send `mcp-tunnels-2026-05-19` in this header.

  - `string`

  - `"computer-use-2024-10-22"`

  - `"computer-use-2025-01-24"`

  - `"output-128k-2025-02-19"`

  - `"mcp-client-2025-04-04"`

  - `"mcp-client-2025-11-20"`

  - `"dev-full-thinking-2025-05-14"`

  - `"interleaved-thinking-2025-05-14"`

  - `"code-execution-2025-05-22"`

  - `"context-1m-2025-08-07"`

  - `"context-management-2025-06-27"`

  - `"model-context-window-exceeded-2025-08-26"`

  - `"fast-mode-2026-02-01"`

  - `"output-300k-2026-03-24"`

  - `"user-profiles-2026-03-24"`

  - `"user-profiles-2026-08-18"`

  - `"user-profiles-2026-09-04"`

  - `"advisor-tool-2026-03-01"`

  - `"managed-agents-2026-04-01"`

  - `"dreaming-2026-04-21"`

  - `"thinking-token-count-2026-05-13"`

  - `"server-side-fallback-2026-06-01"`

  - `"server-side-fallback-2026-07-01"`

  - `"fallback-credit-2026-06-01"`

  - `"fallback-credit-2026-07-01"`

  - `"agent-memory-2026-07-22"`

  - `"mid-conversation-tool-changes-2026-07-01"`

  - `"compact-2026-01-12"`

  - `"computer-use-2025-11-24"`

  - `"mcp-tunnels-2026-06-22"`

  - `"structured-outputs-2025-11-13"`

  - `"task-budgets-2026-03-13"`

  - `"thinking-display-updates-2026-08-18"`

  - `"mid-conversation-output-config-2026-07-01"`

  - `"thinking-binding-controls-2026-08-01"`

  - `"mid-conversation-system-clear-at-2026-08-21"`

  - `"compact-2026-09-04"`

  - `"inline-tools-2026-09-15"`

  - `"mcp-client-2026-09-15"`

  - `"ce-plugins-2026-09-01"`

  - `"spend-limit-reads-2026-09-26"`

  - `"telemetry-destinations-2026-08-11"`

  - `"webhooks-2026-10-07"`

  - `"admin-user-sign-out-2026-10-08"`

  - `"message-threads-2026-08-12"`

  - `"analytics-usage-cost-2026-08-24"`

  - `"experimental-claude-tag-2026-10-21"`

  - `"admin-ip-allowlist-2026-10-22"`

  - `"ce-claude-code-managed-settings-2026-10-06"`

  - `"ce-connectors-2026-09-16"`

  - `"ce-project-tags-2026-10-09"`

  - `"efs-2026-10-01"`

  - `"google-managed-data-controls-2026-09-01"`

  - `"mcp-client-2026-11-21"`

  - `"platform-efs-attestation-2026-11-05"`

  - `"resumption-2026-10-08"`

  - `"thinking-display-titles-2026-12-01"`

  - `"user-profiles-billing-2026-10-01"`

#### Returns

- `BetaOrganizationTunnelCertificate object`

  - `type: "tunnel_certificate"`

    Object type. Always `tunnel_certificate` for Tunnel Certificates.

    default: tunnel_certificate

  - `id: string`

    ID of the Tunnel Certificate.

  - `archived_at: string or null`

    RFC 3339 datetime string indicating when the certificate was archived, or
    `null` if it is not archived.

    format: date-time

  - `created_at: string`

    RFC 3339 datetime string indicating when the certificate was registered.

    format: date-time

  - `expires_at: string or null`

    RFC 3339 datetime string indicating when the certificate expires, or
    `null` if it does not expire.

    format: date-time

  - `fingerprint: string`

    The certificate's SHA-256 fingerprint, as a lowercase hex string.

  - `tunnel_id: string`

    ID of the Tunnel this certificate is registered against.

#### Errors

Any method can also return the general [HTTP errors](https://platform.claude.com/docs/en/api/errors?sdk=http).

Each code below is the value of `error.details.error_code` in the response body.

- `sandbox_egress_restricted` (HTTP status 403)

  The request came from a Claude sandbox with restricted network access, which is not allowed to make this request. Send it from outside the sandbox, or from a sandbox with unrestricted network access.

#### Example

```bash
curl https://api.anthropic.com/v1/organizations/tunnels/$TUNNEL_ID/certificates/$CERTIFICATE_ID/archive \
    -X POST \
    -H 'Content-Length: 0' \
    -H 'anthropic-version: 2026-10-21' \
    -H 'anthropic-beta: mcp-tunnels-2026-05-19' \
    -H "Authorization: Bearer $ANTHROPIC_API_KEY"
```

##### Response (200)

```json
{
  "id": "tcrt_01JmWq4ZxnBvR7tKpY2sLdH9",
  "archived_at": "2024-11-01T23:59:27.427722Z",
  "created_at": "2024-10-30T23:58:27.427722Z",
  "expires_at": "2024-10-30T23:58:27.427722Z",
  "fingerprint": "9f86d081884c7d659a2feaa0c55ad015a3bf4f1b2b0b822cd15d6c15b0f00a08",
  "tunnel_id": "tnl_01Hx9Kp2RtQvMn3sWbYdLcF8",
  "type": "tunnel_certificate"
}
```

## Organization › Analytics › Summaries

### Get Activity Summaries

**GET** `/v1/organizations/analytics/summaries`

Get organization-wide activity summaries for a date range.

Returns one entry per day from `starting_date` (inclusive) to `ending_date`
(exclusive) in `data`, the same `data` / `next_page` envelope as the other
analytics list endpoints; the series is currently returned in full, so
`next_page` is always null.
Data is typically available with a 1-day lag and may be revised by a few
percent over the following days: when `ending_date` is omitted it
defaults to the most recent available day + 1, so the last entry covers
the most recent available day. The series can be scoped to an RBAC group
via `filter[]=rbac_group_id:{id}`. Available to organizations on a Claude
Enterprise plan. Requires an API key with the `read:analytics` scope.

#### Query parameters

- `starting_date: string`

  UTC date in YYYY-MM-DD format. Start of the date range (inclusive). Data is typically available with a 1-day lag (varies by query; the error for a too-recent date names the latest available day) and may be revised by a few percent over the following days. No earlier than 2026-01-01.

  format: date

- `ending_date: optional string`

  UTC date in YYYY-MM-DD format. End of the date range (exclusive). Data is typically available with a 1-day lag, so this can be at most today — which is also the default when omitted, making the last entry cover the most recent available day. Data may be revised by a few percent over the following days. The range may span at most 366 days.

  format: date

- `"filter[]": optional array of string`

  Filters as `dimension:value`. Only `rbac_group_id` is supported (e.g. `filter[]=rbac_group_id:{id}`); repeat the param to OR across groups. Scopes the whole day series to members of the matching group(s), re-aggregated from member-level activity — org-wide seat/invite fields and the adoption rates derived from them are null on scoped rows. `rbac_group_id` accepts the tagged id (`rbac_group_...`, as emitted in responses and by the spend-limits API) or a bare group UUID, and matches users who held the group at any point during each UTC day (time-of-usage attribution). At most 100 entries.

  maxItems: 100

- `limit: optional number`

  Number of results per page (1-1000, default 100). The day series (at most 366 entries) is currently returned in full in a single page, so `limit` does not yet shorten it.

  minimum: 1, maximum: 1000

- `page: optional string`

  Opaque cursor from a previous response's `next_page` field. `next_page` is currently always null, so there is never a cursor to send.

#### Headers

- `"anthropic-version": optional string`

  The version of the Claude API you want to use.

  Read more about versioning and our version history [here](https://platform.claude.com/docs/en/api/versioning?sdk=http).

#### Returns

- `data: array of BetaAnalyticsSingleDayActivitySummary`

  One entry per day in the requested range, ascending by date.

  - `assigned_seat_count: number or null`

    Number of seats currently assigned to members. Null when the response is scoped to an RBAC group — seat assignment is org-wide and has no per-group analogue.

  - `cowork_daily_active_user_count: number`

    Number of users with Cowork activity on the requested day

  - `cowork_monthly_active_user_count: number`

    Number of users with Cowork activity in the 30-day rolling window

  - `cowork_weekly_active_user_count: number`

    Number of users with Cowork activity in the 7-day rolling window

  - `daily_active_user_count: number`

    Number of users with token consumption on the requested day

  - `daily_adoption_rate: number or null`

    Percentage of assigned seats with activity on the requested day (`DAU / assigned_seat_count * 100`). Null when the response is scoped to an RBAC group.

  - `ending_at: string`

    End of the aggregation period (exclusive), UTC midnight in RFC 3339 format (e.g. `2026-01-16T00:00:00Z`).

    format: date-time

  - `monthly_active_user_count: number`

    Number of users with token consumption in the 30-day rolling window

  - `monthly_adoption_rate: number or null`

    Percentage of assigned seats with activity in the 30-day rolling window (`MAU / assigned_seat_count * 100`). Null when the response is scoped to an RBAC group.

  - `pending_invite_count: number or null`

    Number of pending invitations to join the organization. Null when the response is scoped to an RBAC group.

  - `starting_at: string`

    Start of the aggregation period (inclusive), UTC midnight in RFC 3339 format (e.g. `2026-01-15T00:00:00Z`).

    format: date-time

  - `weekly_active_user_count: number`

    Number of users with token consumption in the 7-day rolling window

  - `weekly_adoption_rate: number or null`

    Percentage of assigned seats with activity in the 7-day rolling window (`WAU / assigned_seat_count * 100`). Null when the response is scoped to an RBAC group.

  - `chat_cowork_unified_daily_active_user_count: optional number or null`

    Number of users with activity in Chat and Cowork unified on the requested day. Omitted from the response where Chat and Cowork unified is not available.

  - `chat_cowork_unified_monthly_active_user_count: optional number or null`

    Number of users with activity in Chat and Cowork unified in the 28-day rolling window (30 days when the request filters by `rbac_group_id`). Omitted from the response where Chat and Cowork unified is not available.

  - `chat_cowork_unified_weekly_active_user_count: optional number or null`

    Number of users with activity in Chat and Cowork unified in the 7-day rolling window. Omitted from the response where Chat and Cowork unified is not available.

  - `chat_daily_active_user_count: optional number or null`

    Number of users with claude.ai (chat) activity on the requested day. Omitted from the response while the per-product breakdown is not enabled for this organization.

  - `chat_monthly_active_user_count: optional number or null`

    Number of users with claude.ai (chat) activity in the 30-day rolling window. Omitted from the response while the per-product breakdown is not enabled for this organization.

  - `chat_weekly_active_user_count: optional number or null`

    Number of users with claude.ai (chat) activity in the 7-day rolling window. Omitted from the response while the per-product breakdown is not enabled for this organization.

  - `claude_code_daily_active_user_count: optional number or null`

    Number of users with Claude Code activity on the requested day. Omitted from the response while the per-product breakdown is not enabled for this organization.

  - `claude_code_monthly_active_user_count: optional number or null`

    Number of users with Claude Code activity in the 30-day rolling window. Omitted from the response while the per-product breakdown is not enabled for this organization.

  - `claude_code_weekly_active_user_count: optional number or null`

    Number of users with Claude Code activity in the 7-day rolling window. Omitted from the response while the per-product breakdown is not enabled for this organization.

  - `claude_design_daily_active_user_count: optional number or null`

    Number of users with Claude Design activity on the requested day. Omitted from the response while the per-product breakdown is not enabled for this organization.

  - `claude_design_monthly_active_user_count: optional number or null`

    Number of users with Claude Design activity in the 30-day rolling window. Omitted from the response while the per-product breakdown is not enabled for this organization.

  - `claude_design_weekly_active_user_count: optional number or null`

    Number of users with Claude Design activity in the 7-day rolling window. Omitted from the response while the per-product breakdown is not enabled for this organization.

  - `claude_tag_daily_active_user_count: optional number or null`

    Number of Slack users active in Claude Tag on the requested day. Counts distinct Slack users, including users who have not linked a Claude account, so it can exceed `daily_active_user_count` and `assigned_seat_count`. Null on a day with no measured value, when Claude Tag data cannot be read for the request, and when the response is scoped to an RBAC group, because an unlinked user belongs to no group. Omitted from the response on deployments that do not offer Claude Tag reporting.

  - `claude_tag_monthly_active_user_count: optional number or null`

    Number of Slack users active in Claude Tag in the 28-day rolling window. Counts distinct Slack users, including users who have not linked a Claude account, so it can exceed `daily_active_user_count` and `assigned_seat_count`. Null on a day with no measured value, when Claude Tag data cannot be read for the request, and when the response is scoped to an RBAC group, because an unlinked user belongs to no group. Omitted from the response on deployments that do not offer Claude Tag reporting.

  - `claude_tag_weekly_active_user_count: optional number or null`

    Number of Slack users active in Claude Tag in the 7-day rolling window. Counts distinct Slack users, including users who have not linked a Claude account, so it can exceed `daily_active_user_count` and `assigned_seat_count`. Null on a day with no measured value, when Claude Tag data cannot be read for the request, and when the response is scoped to an RBAC group, because an unlinked user belongs to no group. Omitted from the response on deployments that do not offer Claude Tag reporting.

  - `office_agent_daily_active_user_count: optional number or null`

    Number of users with Claude in Office activity on the requested day. Omitted from the response while the per-product breakdown is not enabled for this organization.

  - `office_agent_monthly_active_user_count: optional number or null`

    Number of users with Claude in Office activity in the 30-day rolling window. Omitted from the response while the per-product breakdown is not enabled for this organization.

  - `office_agent_weekly_active_user_count: optional number or null`

    Number of users with Claude in Office activity in the 7-day rolling window. Omitted from the response while the per-product breakdown is not enabled for this organization.

  - `science_daily_active_user_count: optional number or null`

    Number of users with Claude Science activity on the requested day. Omitted from the response while the per-product breakdown is not enabled for this organization.

  - `science_entitled_user_count: optional number or null`

    Number of users with a Claude Science seat entitlement (per-seat RBAC) at the time of the daily snapshot. The funnel top; independent of the org-level Claude Science toggle. Null when the response is scoped to an RBAC group — entitlement is org-wide and has no per-group analogue. Omitted from the response while the per-product breakdown is not enabled for this organization.

  - `science_monthly_active_user_count: optional number or null`

    Number of users with Claude Science activity in the 30-day rolling window. Omitted from the response while the per-product breakdown is not enabled for this organization.

  - `science_weekly_active_user_count: optional number or null`

    Number of users with Claude Science activity in the 7-day rolling window. Omitted from the response while the per-product breakdown is not enabled for this organization.

- `next_page: string or null`

  Opaque cursor for the next page, or null if no more results. Currently always null: the day series is returned in full.

#### Example

```bash
curl -G https://api.anthropic.com/v1/organizations/analytics/summaries \
    -H 'anthropic-version: 2026-10-21' \
    -H "Authorization: Bearer $ANTHROPIC_API_KEY" \
    -d 'starting_date=2026-09-01'
```

##### Response (200)

```json
{
  "data": [
    {
      "assigned_seat_count": 0,
      "cowork_daily_active_user_count": 0,
      "cowork_monthly_active_user_count": 0,
      "cowork_weekly_active_user_count": 0,
      "daily_active_user_count": 0,
      "daily_adoption_rate": 0,
      "ending_at": "2019-12-27T18:11:19.117Z",
      "monthly_active_user_count": 0,
      "monthly_adoption_rate": 0,
      "pending_invite_count": 0,
      "starting_at": "2019-12-27T18:11:19.117Z",
      "weekly_active_user_count": 0,
      "weekly_adoption_rate": 0,
      "chat_cowork_unified_daily_active_user_count": 0,
      "chat_cowork_unified_monthly_active_user_count": 0,
      "chat_cowork_unified_weekly_active_user_count": 0,
      "chat_daily_active_user_count": 0,
      "chat_monthly_active_user_count": 0,
      "chat_weekly_active_user_count": 0,
      "claude_code_daily_active_user_count": 0,
      "claude_code_monthly_active_user_count": 0,
      "claude_code_weekly_active_user_count": 0,
      "claude_design_daily_active_user_count": 0,
      "claude_design_monthly_active_user_count": 0,
      "claude_design_weekly_active_user_count": 0,
      "claude_tag_daily_active_user_count": 0,
      "claude_tag_monthly_active_user_count": 0,
      "claude_tag_weekly_active_user_count": 0,
      "office_agent_daily_active_user_count": 0,
      "office_agent_monthly_active_user_count": 0,
      "office_agent_weekly_active_user_count": 0,
      "science_daily_active_user_count": 0,
      "science_entitled_user_count": 0,
      "science_monthly_active_user_count": 0,
      "science_weekly_active_user_count": 0
    }
  ],
  "next_page": "next_page"
}
```

## Organization › Analytics › Users

### List User Activity

**GET** `/v1/organizations/analytics/users`

Get per-user activity for a given day, with cursor-based pagination.

Returns activity metrics for each user in the organization, sorted by email
address. Use `group_by[]` for per-RBAC-group aggregates, or `filter[]` to
scope results to specific members, groups, or a chat project. Available
to organizations on a Claude Enterprise plan. Requires an API key with
the `read:analytics` scope.

#### Query parameters

- `date: optional string`

  UTC date in YYYY-MM-DD format. The day to get user activity for. Data is typically available with a 1-day lag (varies by query; the error for a too-recent date names the latest available day) and may be revised by a few percent over the following days. No earlier than 2026-01-01.

  format: date

- `ending_date: optional string`

  UTC date in YYYY-MM-DD format. End of the date range (exclusive); only valid with `starting_date`. Data is typically available with a 1-day lag (varies by query; the error for a too-recent date names the latest available day), so this can be at most today — which is also the default when omitted, resolved once when the first page is served and reused for the rest of the pagination sequence. At most 366 days after `starting_date`.

  format: date

- `"filter[]": optional array of string`

  Filters as `dimension:value`, e.g. `filter[]=rbac_group_id:{id}`. Repeat the param for OR within a dimension and across dimensions for AND. Supported dimensions on this endpoint: `project_id`, `rbac_group_id`, `user_id`. Value forms: `project_id` takes a tagged project id (`claude_proj_...`); `rbac_group_id` takes the tagged id (`rbac_group_...`, as emitted in responses and by the spend-limits API) or a bare group UUID, and matches users who held the group at any point during each covered UTC day (time-of-usage attribution); `user_id` takes a tagged user id (`user_...`), as emitted in responses. An unsupported dimension returns 400. At most 100 entries. A `project_id` filter limits each member's row to their claude.ai chat activity in that project and cannot be combined with `group_by[]` or an `rbac_group_id` filter. On these rows, every count in `chat_cowork_unified_metrics.sessions` is 0, because sessions are not measured per project. On any day a member sent a chat message in Chat and Cowork unified, all of that member's project activity for the day is counted in `chat_cowork_unified_metrics.chat` instead of `chat_metrics`.

  maxItems: 100

- `"group_by[]": optional array of BetaAnalyticsUserGroupBy`

  Dimensions to break results out by (e.g. `group_by[]=rbac_group_id`). Supported on this endpoint: `rbac_group_id`. Rows are already per-member, so the one supported grouping aggregates them per RBAC group instead. Grouped rows carry the requested dimension values as additional fields and paginate like ungrouped responses via `next_page`; an unsupported dimension returns 400. `rbac_group_id` attributes a user to every group they held at any point during each covered UTC day, so grouped rows are not an exclusive partition and can sum above org-level totals. At most 100 entries.

  maxItems: 100

- `limit: optional number`

  Number of results per page (1-1000, default 100).

  minimum: 1, maximum: 1000

- `order: optional BetaAnalyticsOrder`

  Sort direction: `asc` or `desc`. Defaults to `asc` for the endpoint's sort column and to `desc` when `order_by` names a metric (a top-N ranking). Applies to `order_by`, or to the endpoint's default sort field when `order_by` is omitted.

  - `"asc"`

  - `"desc"`

- `order_by: optional string`

  Sort field. Supported on this endpoint: `email_address`, `chat_cowork_unified_metrics.chat.message_count`, `chat_cowork_unified_metrics.sessions.action_count`, `chat_cowork_unified_metrics.sessions.artifacts_created_count`, `chat_cowork_unified_metrics.sessions.file_edit_count`, `chat_cowork_unified_metrics.sessions.message_count`, `chat_metrics.distinct_skills_used_count`, `chat_metrics.message_count`, `claude_code_metrics.core_metrics.artifacts_created_count`, `claude_code_metrics.core_metrics.commit_count`, `claude_code_metrics.core_metrics.distinct_session_count`, `claude_code_metrics.core_metrics.lines_of_code.added_count`, `claude_code_metrics.core_metrics.lines_of_code.removed_count`, `claude_code_metrics.core_metrics.pull_request_count`, `cowork_metrics.action_count`, `cowork_metrics.artifacts_created_count`, `cowork_metrics.distinct_connectors_used_count`, `cowork_metrics.distinct_plugins_used_count`, `cowork_metrics.distinct_session_count`, `cowork_metrics.file_edit_count`, `cowork_metrics.message_count`, `design_metrics.distinct_projects_used_count`, `design_metrics.distinct_session_count`, `design_metrics.message_count`, `last_activity_date`, `office_metrics.excel.distinct_session_count`, `office_metrics.excel.message_count`, `office_metrics.outlook.distinct_session_count`, `office_metrics.outlook.message_count`, `office_metrics.powerpoint.distinct_session_count`, `office_metrics.powerpoint.message_count`, `office_metrics.word.distinct_session_count`, `office_metrics.word.message_count`, `web_search_count`. An unsupported value returns 400. The default is `email_address`. Sending it, or `order` without `order_by`, returns 400 if the request also has `group_by[]`. `last_activity_date` can be used only with `starting_date`. The `chat_cowork_unified_metrics` values can be used only where Chat and Cowork unified is available. With a `project_id` filter, the only metrics supported are `chat_metrics.message_count`, `chat_cowork_unified_metrics.chat.message_count`, and `last_activity_date`.

- `page: optional string`

  Opaque cursor from a previous response's `next_page` field.

- `starting_date: optional string`

  UTC date in YYYY-MM-DD format. Start of a date range (inclusive). Enables rollup mode: one row per entity aggregated over the whole range — addable counters are summed across days, and a distinct count is never summed where summing could double-count (a field's range value is recomputed exactly over the window, approximate with typical error under 2%, null, or — for the creation-event counts, whose per-day values cannot overlap — a per-day sum that is itself exact; each field's own description says which). Use either `date` or `starting_date`, not both. Data is typically available with a 1-day lag (varies by query; the error for a too-recent date names the latest available day) and may be revised by a few percent over the following days. No earlier than 2026-01-01.

  format: date

#### Headers

- `"anthropic-version": optional string`

  The version of the Claude API you want to use.

  Read more about versioning and our version history [here](https://platform.claude.com/docs/en/api/versioning?sdk=http).

#### Returns

- `data: array of BetaAnalyticsUserActivity`

  - `chat_metrics: BetaAnalyticsChatMetrics`

    Claude.ai activity metrics for a single user on a given day.

    - `connectors_used_count: number`

      Number of MCP connector invocations.

    - `distinct_artifacts_created_count: number`

      Number of distinct artifacts created. Exact in date-range mode: a creation belongs to exactly one day, so the per-day counts never overlap and their sum over the window is the exact count of distinct creations in it.

    - `distinct_connectors_used_count: number or null`

      Distinct claude.ai connectors this user used. Excludes calls whose connector could not be identified and all calls from organizations with zero data retention. Approximate (typical error <2%) in date-range mode. Null on aggregated rows where a distinct count cannot be computed.

    - `distinct_conversation_count: number or null`

      Number of distinct conversations the user participated in. Approximate (typical error <2%) in date-range mode. Null on aggregated rows where a distinct count cannot be computed.

    - `distinct_files_uploaded_count: number or null`

      Number of distinct files linked to the user. This includes files they upload and images Claude's tools return while it works, but usually not files Claude delivers to them in Chat. An image or PDF uploaded to a chat while code execution and file creation is on often counts as two files. Long text pasted into Chat usually counts as one file. Approximate (typical error <2%) in date-range mode. Null on aggregated rows where a distinct count cannot be computed.

    - `distinct_projects_created_count: number`

      Number of distinct projects created. Exact in date-range mode: a creation belongs to exactly one day, so the per-day counts never overlap and their sum over the window is the exact count of distinct creations in it.

    - `distinct_projects_used_count: number or null`

      Number of distinct projects used. Approximate (typical error <2%) in date-range mode. Null on aggregated rows where a distinct count cannot be computed.

    - `distinct_shared_artifacts_viewed_count: number or null`

      Number of distinct shared artifacts the user viewed. Approximate (typical error <2%) in date-range mode. Null on aggregated rows where a distinct count cannot be computed.

    - `distinct_skills_used_count: number or null`

      Number of distinct skills used. Approximate (typical error <2%) in date-range mode. Null on aggregated rows where a distinct count cannot be computed.

    - `message_count: number`

      Number of messages sent

    - `shared_conversations_viewed_count: number`

      Number of times the user opened a shared conversation in a project

    - `thinking_message_count: number`

      Number of messages that used extended thinking

  - `claude_apps_tagged_request_count: number or null`

    Number of the user's requests to Claude models that ran under a tag, across all products. A request in a project counts if the project has a tag. Any other request counts if its chat or session has one. A recent day's count can still grow. Null if tags aren't available to the organization, the date range is over 31 days, rows are grouped, the request filters by `rbac_group_id` or `project_id`, or the counts can't be read.

  - `claude_code_metrics: BetaAnalyticsClaudeCodeMetrics`

    Claude Code activity metrics for a single user on a given day.

    - `core_metrics: BetaAnalyticsCoreCodeMetrics`

      Core Claude Code activity metrics for a single user on a given day.

      - `artifacts_created_count: number`

        Number of artifacts created in Claude Code sessions: an artifact counts once, on the day a session first saves it. Counted from 2026-08-17; 0 on earlier days. Exact in date-range mode: a creation belongs to exactly one day, so the per-day counts never overlap and their sum over the window is the exact count of distinct creations in it.

      - `commit_count: number`

        Number of commits made via Claude Code

      - `distinct_session_count: number or null`

        Number of distinct Claude Code sessions. On aggregated rows and in date-range mode: summed per-day distinct counts. A session essentially never spans a UTC day, so the sum is in practice the true distinct count.

      - `lines_of_code: BetaAnalyticsLinesOfCode`

        Lines of code added and removed via Claude Code.

        - `added_count: number`

          Lines of code added

        - `removed_count: number`

          Lines of code removed

      - `pull_request_count: number`

        Number of pull requests created via Claude Code

    - `tool_actions: BetaAnalyticsToolActions`

      Per-tool accepted/rejected counts for Claude Code file modification tools.

      - `edit_tool: BetaAnalyticsToolActionCounts`

        Accepted/rejected counts for a single Claude Code tool type.

        - `accepted_count: number`

          Number of tool proposals accepted

        - `rejected_count: number`

          Number of tool proposals rejected

      - `multi_edit_tool: BetaAnalyticsToolActionCounts`

        Accepted/rejected counts for a single Claude Code tool type.

      - `notebook_edit_tool: BetaAnalyticsToolActionCounts`

        Accepted/rejected counts for a single Claude Code tool type.

      - `write_tool: BetaAnalyticsToolActionCounts`

        Accepted/rejected counts for a single Claude Code tool type.

  - `connector_file_download_count: number or null`

    Number of completed connector file downloads by the user, into any product. File content that a connector takes or returns inside a tool call does not count, which leaves out the Google Drive, Gmail and Microsoft 365 connectors. A transfer on a day when the user had no other activity is not reported. Null if the organization has a customer-managed encryption key, on a row filtered by project, when no covered day was measured, and when the value cannot be read for the request. Counted from 2026-12-14; a date range that starts earlier covers only the days since.

  - `connector_file_upload_count: number or null`

    Number of completed connector file uploads by the user, from any product. File content that a connector takes or returns inside a tool call does not count, which leaves out the Google Drive, Gmail and Microsoft 365 connectors. A transfer on a day when the user had no other activity is not reported. Null if the organization has a customer-managed encryption key, on a row filtered by project, when no covered day was measured, and when the value cannot be read for the request. Counted from 2026-12-14; a date range that starts earlier covers only the days since.

  - `cowork_metrics: BetaAnalyticsCoworkMetrics`

    Cowork activity metrics for a single user on a given day.

    - `action_count: number`

      Number of tool actions completed in Cowork sessions

    - `artifacts_created_count: number`

      Number of artifacts created in Cowork sessions: an artifact counts once, on the day a session first saves it. Counted from 2026-08-17; 0 on earlier days. Exact in date-range mode: a creation belongs to exactly one day, so the per-day counts never overlap and their sum over the window is the exact count of distinct creations in it.

    - `connectors_used_count: number`

      Total number of connector invocations in Cowork sessions

    - `dispatch_turn_count: number`

      Number of Dispatch (background agent) turns completed

    - `distinct_connectors_used_count: number or null`

      Number of distinct connectors used in Cowork sessions. Approximate (typical error <2%) in date-range mode. Null on aggregated rows where a distinct count cannot be computed.

    - `distinct_plugins_used_count: number or null`

      Number of distinct plugins used in Cowork sessions. Null while Cowork plugin-use metrics are not enabled for this organization. Approximate (typical error <2%) in date-range mode. Null on aggregated rows where a distinct count cannot be computed.

    - `distinct_session_count: number or null`

      Number of distinct Cowork sessions. Approximate (typical error <2%) in date-range mode. Null on aggregated rows where a distinct count cannot be computed.

    - `distinct_skills_used_count: number or null`

      Number of distinct skills used in Cowork sessions. Approximate (typical error <2%) in date-range mode. Null on aggregated rows where a distinct count cannot be computed.

    - `edit_tool_count: number or null`

      Number of successful Edit tool calls in Cowork sessions. Null while the file-edit metrics are not enabled for this organization.

    - `file_edit_count: number or null`

      Number of successful file-edit tool calls (Edit, MultiEdit, Write, NotebookEdit) in Cowork sessions. Null, never 0, while the file-edit metrics are not enabled for this organization.

    - `message_count: number`

      Number of messages sent in Cowork sessions

    - `multi_edit_tool_count: number or null`

      Number of successful MultiEdit tool calls in Cowork sessions. Null while the file-edit metrics are not enabled for this organization.

    - `notebook_edit_tool_count: number or null`

      Number of successful NotebookEdit tool calls in Cowork sessions. Null while the file-edit metrics are not enabled for this organization.

    - `plugins_used_count: number or null`

      Total number of plugin invocations in Cowork sessions. Null while Cowork plugin-use metrics are not enabled for this organization.

    - `sessions_with_file_edits_count: number or null`

      Number of distinct Cowork sessions with at least one successful file-edit tool call. Null while the file-edit metrics are not enabled for this organization. Approximate (typical error <2%) in date-range mode. Null on aggregated rows where a distinct count cannot be computed.

    - `skills_used_count: number`

      Total number of skill invocations in Cowork sessions

    - `write_tool_count: number or null`

      Number of successful Write tool calls in Cowork sessions. Null while the file-edit metrics are not enabled for this organization.

  - `design_metrics: BetaAnalyticsDesignMetrics`

    Claude Design activity metrics for a single user on a given day.

    - `distinct_projects_created_count: number`

      Number of distinct Claude Design projects created. Exact in date-range mode: a creation belongs to exactly one day, so the per-day counts never overlap and their sum over the window is the exact count of distinct creations in it.

    - `distinct_projects_used_count: number or null`

      Number of distinct Claude Design projects the user worked in. Approximate (typical error <2%) in date-range mode. Null on aggregated rows where a distinct count cannot be computed.

    - `distinct_session_count: number or null`

      Number of distinct Claude Design sessions. Approximate (typical error <2%) in date-range mode. Null on aggregated rows where a distinct count cannot be computed.

    - `message_count: number`

      Number of messages sent in Claude Design sessions

  - `distinct_user_count: number or null`

    Number of distinct active users represented by this row. Only set for grouped rollups (`group_by[]`); null for per-user rows. In date-range mode, recomputed as an exact distinct count of the group's active members over the requested window, never a sum of per-day values.

  - `office_metrics: BetaAnalyticsOfficeMetrics`

    Office Agent activity metrics for a single user on a given day, broken out by Office product.

    - `excel: BetaAnalyticsOfficeProductMetrics`

      Office Agent activity metrics for a single user on a given day within one Office product.

      - `connectors_used_count: number`

        Number of MCP connector invocations

      - `distinct_connectors_used_count: number or null`

        Number of distinct MCP connectors used. Approximate (typical error <2%) in date-range mode. Null on aggregated rows where a distinct count cannot be computed.

      - `distinct_session_count: number or null`

        Number of distinct Office Agent sessions. Approximate (typical error <2%) in date-range mode. Null on aggregated rows where a distinct count cannot be computed.

      - `distinct_skills_used_count: number or null`

        Number of distinct skills used. Approximate (typical error <2%) in date-range mode. Null on aggregated rows where a distinct count cannot be computed.

      - `message_count: number`

        Number of messages sent

      - `skills_used_count: number`

        Number of skill invocations

    - `outlook: BetaAnalyticsOfficeProductMetrics`

      Office Agent activity metrics for a single user on a given day within one Office product.

    - `powerpoint: BetaAnalyticsOfficeProductMetrics`

      Office Agent activity metrics for a single user on a given day within one Office product.

    - `word: BetaAnalyticsOfficeProductMetrics`

      Office Agent activity metrics for a single user on a given day within one Office product.

  - `science_metrics: BetaAnalyticsScienceMetrics`

    Claude Science activity metrics for a single user on a given day.

    - `delegation_count: number`

      Number of delegations (handoffs to a specialized agent) in Claude Science sessions

    - `distinct_session_count: number or null`

      Number of distinct Claude Science sessions. Approximate (typical error <2%) in date-range mode. Null on aggregated rows where a distinct count cannot be computed.

    - `message_count: number`

      Number of messages sent in Claude Science sessions

    - `remote_compute_job_count: number`

      Number of remote compute jobs launched from Claude Science sessions

    - `skills_used_count: number`

      Total number of skill invocations in Claude Science sessions

  - `user: BetaAnalyticsUser or null`

    The user this row describes. Null on rows aggregated across users.

    - `type: "user"`

      Object type. Always `user`.

      default: user

    - `id: string`

      Tagged user identifier (e.g. `user_...`)

    - `email_address: string`

      Email address of the user

  - `web_search_count: number`

    Number of web searches performed

  - `chat_cowork_unified_metrics: optional BetaAnalyticsChatCoworkUnifiedMetrics or null`

    Activity recorded while the member had Chat and Cowork unified (Cowork's features inside claude.ai chat) turned on, split into `chat` (chat activity) and `sessions` (Cowork activity). Omitted from the response where Chat and Cowork unified is not available.

    - `chat: BetaAnalyticsChatCoworkUnifiedChatMetrics`

      Chat activity recorded while members had Chat and Cowork unified turned
      on.

      - `connectors_used_count: number`

        Same measure as `chat_metrics.connectors_used_count`, for activity recorded while members had Chat and Cowork unified turned on.

      - `distinct_artifacts_created_count: number`

        Same measure as `chat_metrics.distinct_artifacts_created_count`, for activity recorded while members had Chat and Cowork unified turned on. Exact in date-range mode: a creation belongs to exactly one day, so the per-day counts never overlap and their sum over the window is the exact count of distinct creations in it.

      - `distinct_connectors_used_count: number or null`

        Same measure as `chat_metrics.distinct_connectors_used_count`, for activity recorded while members had Chat and Cowork unified turned on. Approximate (typical error <2%) in date-range mode. Null on aggregated rows where a distinct count cannot be computed.

      - `distinct_conversation_count: number or null`

        Number of distinct chat conversations the user participated in while they had Chat and Cowork unified turned on. A chat can be left out on a day when all its messages count in `sessions.message_count`. Approximate (typical error <2%) in date-range mode. Null on aggregated rows where a distinct count cannot be computed.

      - `distinct_files_uploaded_count: number or null`

        Number of distinct files linked to the user while they had Chat and Cowork unified turned on, such as files they upload and images Claude's tools return while it works. Unlike `chat_metrics.distinct_files_uploaded_count`, it often includes files Claude delivers to them in Chat. Long text pasted into Chat usually counts as one file. Approximate (typical error <2%) in date-range mode. Null on aggregated rows where a distinct count cannot be computed.

      - `distinct_projects_created_count: number`

        Same measure as `chat_metrics.distinct_projects_created_count`, for activity recorded while members had Chat and Cowork unified turned on. Exact in date-range mode: a creation belongs to exactly one day, so the per-day counts never overlap and their sum over the window is the exact count of distinct creations in it.

      - `distinct_projects_used_count: number or null`

        Same measure as `chat_metrics.distinct_projects_used_count`, for activity recorded while members had Chat and Cowork unified turned on. Approximate (typical error <2%) in date-range mode. Null on aggregated rows where a distinct count cannot be computed.

      - `distinct_shared_artifacts_viewed_count: number or null`

        Always null: shared-artifact views are not currently measured.

      - `distinct_skills_used_count: number or null`

        Same measure as `chat_metrics.distinct_skills_used_count`, for activity recorded while members had Chat and Cowork unified turned on. Approximate (typical error <2%) in date-range mode. Null on aggregated rows where a distinct count cannot be computed.

      - `message_count: number`

        Number of chat messages sent while members had Chat and Cowork unified
        turned on. A chat can start counting as a Cowork session, for example when
        Claude runs code or edits a file in it. Later messages in that chat can then
        count in `sessions.message_count` instead of here. So don't compare this
        count directly with `chat_metrics.message_count`.

      - `shared_conversations_viewed_count: number`

        Same measure as `chat_metrics.shared_conversations_viewed_count`, for activity recorded while members had Chat and Cowork unified turned on.

      - `thinking_message_count: number`

        Number of chat messages that used extended thinking while members had
        Chat and Cowork unified turned on. It leaves out messages that count in
        `sessions.message_count`, and `sessions` has no thinking count.

    - `sessions: BetaAnalyticsChatCoworkUnifiedSessionsMetrics`

      Cowork session activity recorded while members had Chat and Cowork
      unified turned on.

      - `action_count: number`

        Same measure as `cowork_metrics.action_count`, for activity recorded while members had Chat and Cowork unified turned on.

      - `artifacts_created_count: number`

        Same measure as `cowork_metrics.artifacts_created_count`, for activity recorded while members had Chat and Cowork unified turned on. Exact in date-range mode: a creation belongs to exactly one day, so the per-day counts never overlap and their sum over the window is the exact count of distinct creations in it.

      - `connectors_used_count: number`

        Same measure as `cowork_metrics.connectors_used_count`, for activity recorded while members had Chat and Cowork unified turned on.

      - `dispatch_turn_count: number`

        Same measure as `cowork_metrics.dispatch_turn_count`, for activity recorded while members had Chat and Cowork unified turned on.

      - `distinct_connectors_used_count: number or null`

        Same measure as `cowork_metrics.distinct_connectors_used_count`, for activity recorded while members had Chat and Cowork unified turned on. Approximate (typical error <2%) in date-range mode. Null on aggregated rows where a distinct count cannot be computed.

      - `distinct_plugins_used_count: number or null`

        Same measure as `cowork_metrics.distinct_plugins_used_count`, for activity recorded while members had Chat and Cowork unified turned on. Approximate (typical error <2%) in date-range mode. Null on aggregated rows where a distinct count cannot be computed.

      - `distinct_session_count: number or null`

        Same measure as `cowork_metrics.distinct_session_count`, for activity recorded while members had Chat and Cowork unified turned on. Approximate (typical error <2%) in date-range mode. Null on aggregated rows where a distinct count cannot be computed.

      - `distinct_skills_used_count: number or null`

        Same measure as `cowork_metrics.distinct_skills_used_count`, for activity recorded while members had Chat and Cowork unified turned on. Approximate (typical error <2%) in date-range mode. Null on aggregated rows where a distinct count cannot be computed.

      - `edit_tool_count: number or null`

        Same measure as `cowork_metrics.edit_tool_count`, for activity recorded while members had Chat and Cowork unified turned on.

      - `file_edit_count: number or null`

        Same measure as `cowork_metrics.file_edit_count`, for activity recorded while members had Chat and Cowork unified turned on.

      - `message_count: number`

        Same measure as `cowork_metrics.message_count`, for activity recorded while members had Chat and Cowork unified turned on.

      - `multi_edit_tool_count: number or null`

        Same measure as `cowork_metrics.multi_edit_tool_count`, for activity recorded while members had Chat and Cowork unified turned on. Claude no longer has a multi-edit tool, so expect 0 when not null; each edit is now a separate Edit tool call, counted in `edit_tool_count` and `file_edit_count`.

      - `notebook_edit_tool_count: number or null`

        Same measure as `cowork_metrics.notebook_edit_tool_count`, for activity recorded while members had Chat and Cowork unified turned on.

      - `plugins_used_count: number or null`

        Same measure as `cowork_metrics.plugins_used_count`, for activity recorded while members had Chat and Cowork unified turned on.

      - `sessions_with_file_edits_count: number or null`

        Same measure as `cowork_metrics.sessions_with_file_edits_count`, for activity recorded while members had Chat and Cowork unified turned on. Approximate (typical error <2%) in date-range mode. Null on aggregated rows where a distinct count cannot be computed.

      - `skills_used_count: number`

        Same measure as `cowork_metrics.skills_used_count`, for activity recorded while members had Chat and Cowork unified turned on.

      - `write_tool_count: number or null`

        Same measure as `cowork_metrics.write_tool_count`, for activity recorded while members had Chat and Cowork unified turned on.

  - `claude_tag_metrics: optional BetaAnalyticsClaudeTagMetrics or null`

    Claude Tag activity in Slack by a user who has linked a Claude account. Activity by Slack users who have not linked an account appears only in the `/summaries` Claude Tag counts, so these rows do not add up to those counts. Omitted from the response on deployments that do not offer Claude Tag reporting.

    - `active_day_count: number or null`

      1 on a day the user was active in Claude Tag in Slack, otherwise 0. Summed over the window in date-range mode, so it is the number of active days; on grouped rows, the total of each member's active days. Null when Claude Tag data cannot be read for the request. Otherwise, 0 on a row filtered by project, and null on any other row when no covered day was measured.

    - `active_message_count: number or null`

      Number of the user's Slack messages that made them active: @-mentions, direct messages, group direct message asks, and thread posts Claude answered. Other messages are not counted. Null when Claude Tag data cannot be read for the request. Otherwise, 0 on a row filtered by project, and null on any other row when no covered day was measured.

  - `last_activity_date: optional string or null`

    Most recent UTC day (YYYY-MM-DD) on which the user had any counted activity, within the requested window: equal to the requested `date` in single-day mode, and to the latest active day from `starting_date` (inclusive) to `ending_date` (exclusive) in date-range rollup mode — never a day earlier than the window start. On filtered requests (`filter[]`) only days matching the filter count: with `filter[]=rbac_group_id:{id}` it is the last day the user was active while a member of that group, consistent with the row's other metrics. On grouped (`group_by[]`) rows it is the latest day any member of the group was active (the requested `date` in single-day mode). Omitted from the response while last-activity reporting is not enabled for this organization.

    format: date

  - `rbac_group_id: optional string or null`

    Tagged RBAC group identifier (`rbac_group_...`), matching the spend-limits API spelling. Present only when the request grouped by `rbac_group_id`.

  - `rbac_group_name: optional string or null`

    Resolved RBAC group display name, alongside `rbac_group_id` when name resolution is available. Null if the group has been deleted or its name could not be resolved; `rbac_group_id` remains the stable key.

- `next_page: string or null`

  Opaque cursor for the next page, or null if no more results

#### Example

```bash
curl https://api.anthropic.com/v1/organizations/analytics/users \
    -H 'anthropic-version: 2026-10-21' \
    -H "Authorization: Bearer $ANTHROPIC_API_KEY"
```

##### Response (200)

```json
{
  "data": [
    {
      "chat_metrics": {
        "connectors_used_count": 0,
        "distinct_artifacts_created_count": 0,
        "distinct_connectors_used_count": 0,
        "distinct_conversation_count": 0,
        "distinct_files_uploaded_count": 0,
        "distinct_projects_created_count": 0,
        "distinct_projects_used_count": 0,
        "distinct_shared_artifacts_viewed_count": 0,
        "distinct_skills_used_count": 0,
        "message_count": 0,
        "shared_conversations_viewed_count": 0,
        "thinking_message_count": 0
      },
      "claude_apps_tagged_request_count": 0,
      "claude_code_metrics": {
        "core_metrics": {
          "artifacts_created_count": 0,
          "commit_count": 0,
          "distinct_session_count": 0,
          "lines_of_code": {
            "added_count": 0,
            "removed_count": 0
          },
          "pull_request_count": 0
        },
        "tool_actions": {
          "edit_tool": {
            "accepted_count": 0,
            "rejected_count": 0
          },
          "multi_edit_tool": {
            "accepted_count": 0,
            "rejected_count": 0
          },
          "notebook_edit_tool": {
            "accepted_count": 0,
            "rejected_count": 0
          },
          "write_tool": {
            "accepted_count": 0,
            "rejected_count": 0
          }
        }
      },
      "connector_file_download_count": 0,
      "connector_file_upload_count": 0,
      "cowork_metrics": {
        "action_count": 0,
        "artifacts_created_count": 0,
        "connectors_used_count": 0,
        "dispatch_turn_count": 0,
        "distinct_connectors_used_count": 0,
        "distinct_plugins_used_count": 0,
        "distinct_session_count": 0,
        "distinct_skills_used_count": 0,
        "edit_tool_count": 0,
        "file_edit_count": 0,
        "message_count": 0,
        "multi_edit_tool_count": 0,
        "notebook_edit_tool_count": 0,
        "plugins_used_count": 0,
        "sessions_with_file_edits_count": 0,
        "skills_used_count": 0,
        "write_tool_count": 0
      },
      "design_metrics": {
        "distinct_projects_created_count": 0,
        "distinct_projects_used_count": 0,
        "distinct_session_count": 0,
        "message_count": 0
      },
      "distinct_user_count": 0,
      "office_metrics": {
        "excel": {
          "connectors_used_count": 0,
          "distinct_connectors_used_count": 0,
          "distinct_session_count": 0,
          "distinct_skills_used_count": 0,
          "message_count": 0,
          "skills_used_count": 0
        },
        "outlook": {
          "connectors_used_count": 0,
          "distinct_connectors_used_count": 0,
          "distinct_session_count": 0,
          "distinct_skills_used_count": 0,
          "message_count": 0,
          "skills_used_count": 0
        },
        "powerpoint": {
          "connectors_used_count": 0,
          "distinct_connectors_used_count": 0,
          "distinct_session_count": 0,
          "distinct_skills_used_count": 0,
          "message_count": 0,
          "skills_used_count": 0
        },
        "word": {
          "connectors_used_count": 0,
          "distinct_connectors_used_count": 0,
          "distinct_session_count": 0,
          "distinct_skills_used_count": 0,
          "message_count": 0,
          "skills_used_count": 0
        }
      },
      "science_metrics": {
        "delegation_count": 0,
        "distinct_session_count": 0,
        "message_count": 0,
        "remote_compute_job_count": 0,
        "skills_used_count": 0
      },
      "user": {
        "id": "id",
        "email_address": "email_address",
        "type": "user"
      },
      "web_search_count": 0,
      "chat_cowork_unified_metrics": {
        "chat": {
          "connectors_used_count": 0,
          "distinct_artifacts_created_count": 0,
          "distinct_connectors_used_count": 0,
          "distinct_conversation_count": 0,
          "distinct_files_uploaded_count": 0,
          "distinct_projects_created_count": 0,
          "distinct_projects_used_count": 0,
          "distinct_shared_artifacts_viewed_count": 0,
          "distinct_skills_used_count": 0,
          "message_count": 0,
          "shared_conversations_viewed_count": 0,
          "thinking_message_count": 0
        },
        "sessions": {
          "action_count": 0,
          "artifacts_created_count": 0,
          "connectors_used_count": 0,
          "dispatch_turn_count": 0,
          "distinct_connectors_used_count": 0,
          "distinct_plugins_used_count": 0,
          "distinct_session_count": 0,
          "distinct_skills_used_count": 0,
          "edit_tool_count": 0,
          "file_edit_count": 0,
          "message_count": 0,
          "multi_edit_tool_count": 0,
          "notebook_edit_tool_count": 0,
          "plugins_used_count": 0,
          "sessions_with_file_edits_count": 0,
          "skills_used_count": 0,
          "write_tool_count": 0
        }
      },
      "claude_tag_metrics": {
        "active_day_count": 0,
        "active_message_count": 0
      },
      "last_activity_date": "2019-12-27",
      "rbac_group_id": "rbac_group_id",
      "rbac_group_name": "rbac_group_name"
    }
  ],
  "next_page": "next_page"
}
```

## Organization › Analytics › Apps › Chat › Projects

### Get Chat Project Usage

**GET** `/v1/organizations/analytics/apps/chat/projects`

Get per-project activity for a given day, with cursor-based pagination.

Returns activity metrics for each project in the organization, sorted by
project ID. Use `group_by[]` to break projects out per member or per RBAC
group, and `filter[]` to scope results; the parameter descriptions list the
supported dimensions. Available to organizations on a Claude Enterprise
plan. Requires an API key with the `read:analytics` scope.

#### Query parameters

- `date: optional string`

  UTC date in YYYY-MM-DD format. The day to get project activity for. Data is typically available with a 1-day lag (varies by query; the error for a too-recent date names the latest available day) and may be revised by a few percent over the following days. No earlier than 2026-01-01.

  format: date

- `ending_date: optional string`

  UTC date in YYYY-MM-DD format. End of the date range (exclusive); only valid with `starting_date`. Data is typically available with a 1-day lag (varies by query; the error for a too-recent date names the latest available day), so this can be at most today — which is also the default when omitted, resolved once when the first page is served and reused for the rest of the pagination sequence. At most 366 days after `starting_date`.

  format: date

- `"filter[]": optional array of string`

  Filters as `dimension:value`, e.g. `filter[]=rbac_group_id:{id}`. Repeat the param for OR within a dimension and across dimensions for AND. Supported dimensions on this endpoint: `project_id`, `rbac_group_id`, `user_id`. Value forms: `project_id` takes a tagged project id (`claude_proj_...`); `rbac_group_id` takes the tagged id (`rbac_group_...`, as emitted in responses and by the spend-limits API) or a bare group UUID, and matches users who held the group at any point during each covered UTC day (time-of-usage attribution); `user_id` takes a tagged user id (`user_...`), as emitted in responses. An unsupported dimension returns 400. At most 100 entries.

  maxItems: 100

- `"group_by[]": optional array of BetaAnalyticsProjectGroupBy`

  Dimensions to break results out by (e.g. `group_by[]=user_id`). Supported on this endpoint: `rbac_group_id`, `user_id`. Grouped rows carry the requested dimension values as additional fields and paginate like ungrouped responses via `next_page`; an unsupported dimension returns 400. `rbac_group_id` attributes a user to every group they held at any point during each covered UTC day, so grouped rows are not an exclusive partition and can sum above org-level totals. At most 100 entries.

  maxItems: 100

  - `"rbac_group_id"`

  - `"user_id"`

- `limit: optional number`

  Number of results per page (1-1000, default 100).

  minimum: 1, maximum: 1000

- `order: optional BetaAnalyticsOrder`

  Sort direction: `asc` or `desc`. Defaults to `asc` for the endpoint's sort column and to `desc` when `order_by` names a metric (a top-N ranking). Applies to `order_by`, or to the endpoint's default sort field when `order_by` is omitted.

  - `"asc"`

  - `"desc"`

- `order_by: optional string`

  Sort field. Supported on this endpoint: `project_id`. An unsupported value returns 400. The default is `project_id`. Sending it, or `order` without `order_by`, returns 400 if the request also has `group_by[]` or a filter on `rbac_group_id` or `user_id`.

- `page: optional string`

  Opaque cursor from a previous response's `next_page` field.

- `starting_date: optional string`

  UTC date in YYYY-MM-DD format. Start of a date range (inclusive). Enables rollup mode: one row per entity aggregated over the whole range — addable counters are summed across days, and a distinct count is never summed where summing could double-count (a field's range value is recomputed exactly over the window, approximate with typical error under 2%, null, or — for the creation-event counts, whose per-day values cannot overlap — a per-day sum that is itself exact; each field's own description says which). Use either `date` or `starting_date`, not both. Data is typically available with a 1-day lag (varies by query; the error for a too-recent date names the latest available day) and may be revised by a few percent over the following days. No earlier than 2026-01-01.

  format: date

#### Headers

- `"anthropic-version": optional string`

  The version of the Claude API you want to use.

  Read more about versioning and our version history [here](https://platform.claude.com/docs/en/api/versioning?sdk=http).

#### Returns

- `data: array of BetaAnalyticsProjectActivity`

  - `created_at: string or null`

    Project creation timestamp in RFC 3339 format. Null if the project was deleted before attribution was recorded.

    format: date-time

  - `created_by: BetaAnalyticsUser or null`

    User who created the project. Null if the project was deleted before attribution was recorded, or if the creator's account no longer exists.

    - `type: "user"`

      Object type. Always `user`.

      default: user

    - `id: string`

      Tagged user identifier (e.g. `user_...`)

    - `email_address: string`

      Email address of the user

  - `distinct_conversation_count: number or null`

    Number of distinct conversations in the project. Null on aggregated rows where a distinct count cannot be computed.

  - `distinct_user_count: number`

    Number of distinct users who used the project on the requested day, or, in date-range mode, over the requested window — recomputed as an exact distinct count over the window, never a sum of per-day values.

  - `message_count: number`

    Number of messages sent in the project on the requested day

  - `project_id: string`

    Tagged project identifier (e.g. `claude_proj_...`)

  - `project_name: string`

    Name of the project

  - `rbac_group_id: optional string or null`

    Tagged RBAC group identifier (`rbac_group_...`), matching the spend-limits API spelling. Present only when the request grouped by `rbac_group_id`.

  - `rbac_group_name: optional string or null`

    Resolved RBAC group display name, alongside `rbac_group_id` when name resolution is available. Null if the group has been deleted or its name could not be resolved; `rbac_group_id` remains the stable key.

  - `user_id: optional string or null`

    Tagged user identifier (e.g. `user_...`). Present only when the request grouped by `user_id`.

- `next_page: string or null`

  Opaque cursor for the next page, or null if no more results

#### Example

```bash
curl https://api.anthropic.com/v1/organizations/analytics/apps/chat/projects \
    -H 'anthropic-version: 2026-10-21' \
    -H "Authorization: Bearer $ANTHROPIC_API_KEY"
```

##### Response (200)

```json
{
  "data": [
    {
      "created_at": "2019-12-27T18:11:19.117Z",
      "created_by": {
        "id": "id",
        "email_address": "email_address",
        "type": "user"
      },
      "distinct_conversation_count": 0,
      "distinct_user_count": 0,
      "message_count": 0,
      "project_id": "project_id",
      "project_name": "project_name",
      "rbac_group_id": "rbac_group_id",
      "rbac_group_name": "rbac_group_name",
      "user_id": "user_id"
    }
  ],
  "next_page": "next_page"
}
```

## Organization › Analytics › Projects

### Get Project Usage

**GET** `/v1/organizations/analytics/projects`

Get per-project activity for a given day, with cursor-based pagination.

Returns activity metrics for each project in the new projects experience,
sorted by project ID. Classic projects are reported by
`/apps/chat/projects` instead. Use `group_by[]` to break projects out per
member or per RBAC group, and `filter[]` to scope results; the parameter
descriptions list the supported dimensions. Available to organizations on
a Claude Enterprise plan. Requires an API key with the `read:analytics`
scope.

#### Query parameters

- `date: optional string`

  UTC date in YYYY-MM-DD format. The day to get project activity for. Data is typically available with a 1-day lag (varies by query; the error for a too-recent date names the latest available day) and may be revised by a few percent over the following days. No earlier than 2026-01-01.

  format: date

- `ending_date: optional string`

  UTC date in YYYY-MM-DD format. End of the date range (exclusive); only valid with `starting_date`. Data is typically available with a 1-day lag (varies by query; the error for a too-recent date names the latest available day), so this can be at most today — which is also the default when omitted, resolved once when the first page is served and reused for the rest of the pagination sequence. At most 366 days after `starting_date`.

  format: date

- `"filter[]": optional array of string`

  Filters as `dimension:value`, e.g. `filter[]=rbac_group_id:{id}`. Repeat the param for OR within a dimension and across dimensions for AND. Supported dimensions on this endpoint: `project_id`, `rbac_group_id`, `user_id`. Value forms: `project_id` takes a tagged project id (`chan_...`); `rbac_group_id` takes the tagged id (`rbac_group_...`, as emitted in responses and by the spend-limits API) or a bare group UUID, and matches users who held the group at any point during each covered UTC day (time-of-usage attribution); `user_id` takes a tagged user id (`user_...`), as emitted in responses. An unsupported dimension returns 400. At most 100 entries.

  maxItems: 100

- `"group_by[]": optional array of BetaAnalyticsSessionProjectGroupBy`

  Dimensions to break results out by (e.g. `group_by[]=user_id`). Supported on this endpoint: `rbac_group_id`, `user_id`. Grouped rows carry the requested dimension values as additional fields and paginate like ungrouped responses via `next_page`; an unsupported dimension returns 400. `rbac_group_id` attributes a user to every group they held at any point during each covered UTC day, so grouped rows are not an exclusive partition and can sum above org-level totals. At most 100 entries.

  maxItems: 100

  - `"rbac_group_id"`

  - `"user_id"`

- `limit: optional number`

  Number of results per page (1-1000, default 100).

  minimum: 1, maximum: 1000

- `order: optional BetaAnalyticsOrder`

  Sort direction: `asc` or `desc`. Defaults to `asc` for the endpoint's sort column and to `desc` when `order_by` names a metric (a top-N ranking). Applies to `order_by`, or to the endpoint's default sort field when `order_by` is omitted.

  - `"asc"`

  - `"desc"`

- `order_by: optional string`

  Sort field. Supported on this endpoint: `project_id`, `attributed_list_price`, `estimated_overage_spend`. An unsupported value returns 400. The default is `project_id`. Sending it, or `order` without `order_by`, returns 400 if the request also has `group_by[]` or a filter on `rbac_group_id` or `user_id`. `attributed_list_price` and `estimated_overage_spend` can be used only with `starting_date`.

- `page: optional string`

  Opaque cursor from a previous response's `next_page` field.

- `starting_date: optional string`

  UTC date in YYYY-MM-DD format. Start of a date range (inclusive). Enables rollup mode: one row per entity aggregated over the whole range — addable counters are summed across days, and a distinct count is never summed where summing could double-count (a field's range value is recomputed exactly over the window, approximate with typical error under 2%, null, or — for the creation-event counts, whose per-day values cannot overlap — a per-day sum that is itself exact; each field's own description says which). Use either `date` or `starting_date`, not both. Data is typically available with a 1-day lag (varies by query; the error for a too-recent date names the latest available day) and may be revised by a few percent over the following days. No earlier than 2026-01-01.

  format: date

#### Headers

- `"anthropic-version": optional string`

  The version of the Claude API you want to use.

  Read more about versioning and our version history [here](https://platform.claude.com/docs/en/api/versioning?sdk=http).

#### Returns

- `data: array of BetaAnalyticsSessionProjectActivity`

  - `attributed_list_price: string or null`

    List-price (rate-card) value of the requests sessions made in this project, as a decimal string in the minor unit of `currency`. Undiscounted, and it does not tie to billed spend. Null under the same conditions as `estimated_overage_spend`.

  - `created_at: string or null`

    Project creation timestamp in RFC 3339 format. Null if no creation was recorded.

    format: date-time

  - `created_by: BetaAnalyticsProjectCreatorActor or null`

    User who created the project. Null if no creation was recorded, or if the creator's account no longer exists.

    - `type: "user_actor"`

      Actor type. Always `user_actor`.

      default: user_actor

    - `email_address: string`

      Email address of the user

    - `user_id: string`

      Tagged user identifier (e.g. `user_...`)

  - `currency: string or null`

    Currency for this row's monetary fields (`estimated_overage_spend` and `attributed_list_price`), as an uppercase ISO-4217 code. Always "USD" when either amount is populated; null whenever both amounts are null.

  - `distinct_session_count: number or null`

    Number of sessions (the project chat or a thread) that made at least one request to Claude. A failed or cancelled request counts only if its list price is above zero. Null on aggregated rows where a distinct count cannot be computed.

  - `distinct_user_count: number`

    Number of distinct users with activity in the project on the requested day, or, in date-range mode, over the requested window — recomputed as an exact distinct count over the window, never a sum of per-day values. A user has activity if they sent a message, or if a session or routine they started made a request to Claude. A failed or cancelled request counts only if its list price is above zero.

  - `estimated_overage_spend: string or null`

    Estimated overage spend attributed to this project, as a decimal string in the minor unit of `currency` (cents for USD): an allocation of each member's daily post-discount, pre-credit metered overage spend on each product these sessions billed under, across that member's projects, in proportion to the list price of the requests their sessions made in each. Usage outside a project is not represented. An estimate, not a billing number. Null when spend reporting is not enabled for this organization or spend data is temporarily unavailable. Date-range rollup mode returns the window's sum.

  - `message_count: number`

    Number of messages users sent in the project on the requested day

  - `project_id: string`

    Tagged project identifier (e.g. `chan_...`)

  - `project_name: string or null`

    Name a member gave the project. Null when there is no name to show: the project has no name, is private, is deleted, or cannot be resolved.

  - `project_status: BetaAnalyticsSessionProjectStatus or null`

    State of the project now, not on the requested day. `active` or `archived`, or null when the project is deleted or cannot be resolved. More values may be added.

    - `"active"`

    - `"archived"`

  - `product: optional string or null`

    Product the project's usage bills under for its whole life, set when the project is created: `claude_code` or `chat_cowork_unified` (Chat and Cowork unified). Omitted when the product is not known. More values may be added. Not a `group_by[]` or `filter[]` dimension here.

  - `rbac_group_id: optional string or null`

    Tagged RBAC group identifier (`rbac_group_...`), matching the spend-limits API spelling. Present only when the request grouped by `rbac_group_id`.

  - `rbac_group_name: optional string or null`

    Resolved RBAC group display name, alongside `rbac_group_id` when name resolution is available. Null if the group has been deleted or its name could not be resolved; `rbac_group_id` remains the stable key.

  - `user_id: optional string or null`

    Tagged user identifier (e.g. `user_...`). Present only when the request grouped by `user_id`.

- `next_page: string or null`

  Opaque cursor for the next page, or null if no more results

#### Example

```bash
curl https://api.anthropic.com/v1/organizations/analytics/projects \
    -H 'anthropic-version: 2026-10-21' \
    -H "Authorization: Bearer $ANTHROPIC_API_KEY"
```

##### Response (200)

```json
{
  "data": [
    {
      "attributed_list_price": "attributed_list_price",
      "created_at": "2019-12-27T18:11:19.117Z",
      "created_by": {
        "email_address": "email_address",
        "type": "user_actor",
        "user_id": "user_id"
      },
      "currency": "currency",
      "distinct_session_count": 0,
      "distinct_user_count": 0,
      "estimated_overage_spend": "estimated_overage_spend",
      "message_count": 0,
      "project_id": "project_id",
      "project_name": "project_name",
      "project_status": "active",
      "product": "product",
      "rbac_group_id": "rbac_group_id",
      "rbac_group_name": "rbac_group_name",
      "user_id": "user_id"
    }
  ],
  "next_page": "next_page"
}
```

## Organization › Analytics › Connectors

### Get Connector Usage

**GET** `/v1/organizations/analytics/connectors`

Get per-connector usage for a given day, with cursor-based pagination.

Returns connector usage metrics for the organization, sorted by connector
name. Connector names are normalized from their various sources — for
example, "Atlassian MCP server" and "mcp-atlassian" both appear as
"atlassian". Use `group_by[]` to break usage out per member, per RBAC
group, or per product surface, and `filter[]` to scope results; the
parameter descriptions list the supported dimensions. Available to
organizations on a Claude Enterprise plan. Requires an API key with the
`read:analytics` scope.

#### Query parameters

- `date: optional string`

  UTC date in YYYY-MM-DD format. The day to get connector usage for. Data is typically available with a 1-day lag (varies by query; the error for a too-recent date names the latest available day) and may be revised by a few percent over the following days. No earlier than 2026-01-01.

  format: date

- `ending_date: optional string`

  UTC date in YYYY-MM-DD format. End of the date range (exclusive); only valid with `starting_date`. Data is typically available with a 1-day lag (varies by query; the error for a too-recent date names the latest available day), so this can be at most today — which is also the default when omitted, resolved once when the first page is served and reused for the rest of the pagination sequence. At most 366 days after `starting_date`.

  format: date

- `"filter[]": optional array of string`

  Filters as `dimension:value`, e.g. `filter[]=rbac_group_id:{id}`. Repeat the param for OR within a dimension and across dimensions for AND. Supported dimensions on this endpoint: `connector_name`, `product`, `rbac_group_id`, `user_id`. Value forms: `connector_name` matches case-insensitively, a display name such as 'GitHub MCP' also matches its normalized stored form ('github'), and for rows whose `connector_name` is an opaque connector id the connector's display name (`connector_display_name`) also matches; `product` is one of `chat_cowork_unified`, `chat`, `claude_code`, `cowork`, or `office_agent`; `rbac_group_id` takes the tagged id (`rbac_group_...`, as emitted in responses and by the spend-limits API) or a bare group UUID, and matches users who held the group at any point during each covered UTC day (time-of-usage attribution); `user_id` takes a tagged user id (`user_...`), as emitted in responses. An unsupported dimension returns 400. At most 100 entries. `chat_cowork_unified` is accepted as a `product` value only where Chat and Cowork unified is available.

  maxItems: 100

- `"group_by[]": optional array of BetaAnalyticsConnectorGroupBy`

  Dimensions to break results out by (e.g. `group_by[]=user_id`). Supported on this endpoint: `product`, `rbac_group_id`, `user_id`. Grouped rows carry the requested dimension values as additional fields and paginate like ungrouped responses via `next_page`; an unsupported dimension returns 400. `rbac_group_id` attributes a user to every group they held at any point during each covered UTC day, so grouped rows are not an exclusive partition and can sum above org-level totals. At most 100 entries.

  maxItems: 100

  - `"product"`

  - `"rbac_group_id"`

  - `"user_id"`

- `limit: optional number`

  Number of results per page (1-1000, default 100).

  minimum: 1, maximum: 1000

- `order: optional BetaAnalyticsOrder`

  Sort direction: `asc` or `desc`. Defaults to `asc` for the endpoint's sort column and to `desc` when `order_by` names a metric (a top-N ranking). Applies to `order_by`, or to the endpoint's default sort field when `order_by` is omitted.

  - `"asc"`

  - `"desc"`

- `order_by: optional string`

  Sort field. Supported on this endpoint: `connector_name`, `distinct_user_count`, `read_call_count`, `unclassified_call_count`, `write_call_count`. An unsupported value returns 400. The default is `connector_name`. Sending it, or `order` without `order_by`, returns 400 if the request also has `group_by[]` or a filter on `product`, `rbac_group_id`, or `user_id`. `read_call_count`, `write_call_count`, and `unclassified_call_count` return 400 when the requested dates include a day before 2026-05-29.

- `page: optional string`

  Opaque cursor from a previous response's `next_page` field.

- `starting_date: optional string`

  UTC date in YYYY-MM-DD format. Start of a date range (inclusive). Enables rollup mode: one row per entity aggregated over the whole range — addable counters are summed across days, and a distinct count is never summed where summing could double-count (a field's range value is recomputed exactly over the window, approximate with typical error under 2%, null, or — for the creation-event counts, whose per-day values cannot overlap — a per-day sum that is itself exact; each field's own description says which). Use either `date` or `starting_date`, not both. Data is typically available with a 1-day lag (varies by query; the error for a too-recent date names the latest available day) and may be revised by a few percent over the following days. No earlier than 2026-01-01.

  format: date

#### Headers

- `"anthropic-version": optional string`

  The version of the Claude API you want to use.

  Read more about versioning and our version history [here](https://platform.claude.com/docs/en/api/versioning?sdk=http).

#### Returns

- `data: array of BetaAnalyticsConnectorActivity`

  - `chat_metrics: BetaAnalyticsConnectorChatMetrics`

    Claude.ai activity metrics for a single connector on a given day.

    - `distinct_conversation_connector_used_count: number or null`

      Number of distinct conversations in which the connector was used. Approximate (typical error <2%) in date-range mode. Null on aggregated rows where a distinct count cannot be computed.

  - `claude_code_metrics: BetaAnalyticsConnectorClaudeCodeMetrics`

    Claude Code activity metrics for a single connector on a given day.

    - `distinct_session_connector_used_count: number or null`

      Number of distinct Claude Code sessions in which the connector was used. Approximate (typical error <2%) in date-range mode. Null on aggregated rows where a distinct count cannot be computed.

  - `connector_display_name: string or null`

    Human-readable display name for rows whose `connector_name` is an opaque connector id rather than a readable name, resolved at request time from the organization's connectors (including connectors that have since been removed). `connector_name` remains the row's stable key for sorting and pagination, and `filter[]=connector_name:{value}` also matches these rows by display name. Display names are not unique, and the same connector's claude.ai usage can appear under a separate row with a readable `connector_name`. Null when `connector_name` is already a readable name, when the id cannot be resolved to one of the organization's connectors, or when display-name resolution is not enabled for this organization.

  - `connector_name: string`

    Name of the connector. Some rows carry an opaque connector id here instead of a readable name; `connector_display_name` holds the resolved name for those rows.

  - `cowork_metrics: BetaAnalyticsConnectorCoworkMetrics`

    Cowork activity metrics for a single connector on a given day.

    - `distinct_session_connector_used_count: number or null`

      Number of distinct Cowork sessions in which the connector was used. Approximate (typical error <2%) in date-range mode. Null on aggregated rows where a distinct count cannot be computed.

  - `distinct_user_count: number`

    Number of distinct users who used the connector on the requested day, or, in date-range mode, over the requested window — recomputed as an exact distinct count over the window, never a sum of per-day values.

  - `individual_auth_distinct_user_count: number or null`

    Number of distinct users whose use of this connector on the requested day ran on their own individual credential, connected through their own consent flow. Companion bucket to `managed_auth_distinct_user_count`, which carries the measurement, attribution, and null rules. Users whose requests used no stored credential count in neither bucket.

  - `managed_auth_distinct_user_count: number or null`

    Number of distinct users whose use of this connector on the requested day ran on Enterprise Managed Auth (an organization-managed credential provisioned through the organization's identity provider), read from the token record each request used. Null, never 0, when managed-auth reporting is not enabled for the organization, the value cannot be attributed to the row, no credentialed requests and no managed-token mint events (a managed credential being provisioned for a user's use of the connector) were observed that day, or the day predates 2026-07-01, the first day the backing data exists (forward-only data, no backfill). When credentialed requests or mint events were observed and attributed, both managed-auth fields populate, reporting 0 for a bucket with no users; the two counts are independent, not a partition — a user whose requests that day used both kinds of credential counts in both. Mint events carry user but not surface attribution, so they count as observed auth activity on `user_id` and `rbac_group_id` cuts — attributed to the user the credential was provisioned for — but never on a cut that references `product` (group or filter). Date-range rollup mode (`starting_date`/`ending_date`) computes both fields exactly over the window — distinct users with at least one qualifying day — when the whole window starts on or after 2026-07-01, with the null-versus-0 and mint-event rules applying with the window in place of the day; a range starting earlier reports every managed-auth field as null, never a partial-window value.

  - `office_metrics: BetaAnalyticsConnectorOfficeMetrics`

    Office Agent activity metrics for a single connector on a given day, broken out by Office product.

    - `excel: BetaAnalyticsConnectorOfficeProductMetrics`

      Office Agent activity metrics for a single connector on a given day within one Office product.

      - `distinct_session_connector_used_count: number or null`

        Number of distinct Office Agent sessions in which the connector was used. Approximate (typical error <2%) in date-range mode. Null on aggregated rows where a distinct count cannot be computed.

    - `outlook: BetaAnalyticsConnectorOfficeProductMetrics`

      Office Agent activity metrics for a single connector on a given day within one Office product.

    - `powerpoint: BetaAnalyticsConnectorOfficeProductMetrics`

      Office Agent activity metrics for a single connector on a given day within one Office product.

    - `word: BetaAnalyticsConnectorOfficeProductMetrics`

      Office Agent activity metrics for a single connector on a given day within one Office product.

  - `read_call_count: number or null`

    Number of connector tool calls on the requested day whose trusted read-only annotation marked them read-only. Call count, not distinct users. Every call recorded on a classified surface lands in exactly one of `read_call_count`, `write_call_count`, or `unclassified_call_count`, so the three sum to the day's classified calls. Classification is forward-only per surface: claude.ai from 2026-06-01, Claude Code from 2026-05-30, Claude in Office from 2026-05-29, Cowork from 2026-06-02 (Cowork clients predating annotation forwarding land in `unclassified_call_count`). Null, never 0, when the value cannot be stated: the read/write split is not enabled for this organization, or the day predates 2026-05-29. For a date-range total, sum the per-day values, but treat a window that extends before 2026-05-29 as null rather than summing only its covered days — date-range rollup mode (`starting_date`/`ending_date`) applies both rules server-side.

  - `unclassified_call_count: number or null`

    Number of connector tool calls on the requested day with no trusted read-only annotation — the annotation is optional in the MCP spec and is discarded when connector access controls are active, so unclassified calls are common. This field shows how much of the day's classified activity the read/write split actually covers. Call count, not distinct users. One of the three call-classification buckets; see `read_call_count` for the per-surface data-start dates, null conditions, and date-range guidance.

  - `write_call_count: number or null`

    Number of connector tool calls on the requested day whose trusted read-only annotation marked them not read-only. Call count, not distinct users. One of the three call-classification buckets; see `read_call_count` for the per-surface data-start dates, null conditions, and date-range guidance.

  - `chat_cowork_unified_metrics: optional BetaAnalyticsConnectorChatCoworkUnifiedMetrics or null`

    Connector use recorded while members had Chat and Cowork unified (Cowork's features inside claude.ai chat) turned on, split into chat conversations and Cowork sessions. A count is null in date-range mode where it cannot be computed. Omitted from the response where Chat and Cowork unified is not available.

    - `chat: BetaAnalyticsConnectorChatCoworkUnifiedChatMetrics`

      A connector's use in chat conversations recorded while members had
      Chat and Cowork unified turned on.

      - `distinct_conversation_connector_used_count: number or null`

        Same measure as `chat_metrics.distinct_conversation_connector_used_count`, for activity recorded while members had Chat and Cowork unified turned on. Approximate (typical error <2%) in date-range mode. Null on aggregated rows where a distinct count cannot be computed.

    - `sessions: BetaAnalyticsConnectorChatCoworkUnifiedSessionsMetrics`

      A connector's use in Cowork sessions recorded while members had
      Chat and Cowork unified turned on.

      - `distinct_session_connector_used_count: number or null`

        Same measure as `cowork_metrics.distinct_session_connector_used_count`, for activity recorded while members had Chat and Cowork unified turned on. Approximate (typical error <2%) in date-range mode. Null on aggregated rows where a distinct count cannot be computed.

  - `product: optional string or null`

    Product that produced this row's activity: one of `chat`, `claude_code`, `cowork`, `office_agent`, or `chat_cowork_unified` (Chat and Cowork unified). These are the canonical Cost & Usage product names; an `office_agent` row's per-surface breakdown is in its `office_metrics`. On `/plugins` only `cowork`, `claude_code` and `chat_cowork_unified` occur (the only surfaces with plugin attribution); on `/artifacts` only `chat`, `claude_code`, `cowork` and `chat_cowork_unified` occur (the surfaces that create artifacts); `/apps/chat/projects` does not support the product dimension (a `product` entry in `group_by[]` or `filter[]` there is rejected). Present only when the request grouped by `product`.

  - `rbac_group_id: optional string or null`

    Tagged RBAC group identifier (`rbac_group_...`), matching the spend-limits API spelling. Present only when the request grouped by `rbac_group_id`.

  - `rbac_group_name: optional string or null`

    Resolved RBAC group display name, alongside `rbac_group_id` when name resolution is available. Null if the group has been deleted or its name could not be resolved; `rbac_group_id` remains the stable key.

  - `user_id: optional string or null`

    Tagged user identifier (e.g. `user_...`). Present only when the request grouped by `user_id`.

- `next_page: string or null`

  Opaque cursor for the next page, or null if no more results

#### Example

```bash
curl https://api.anthropic.com/v1/organizations/analytics/connectors \
    -H 'anthropic-version: 2026-10-21' \
    -H "Authorization: Bearer $ANTHROPIC_API_KEY"
```

##### Response (200)

```json
{
  "data": [
    {
      "chat_metrics": {
        "distinct_conversation_connector_used_count": 0
      },
      "claude_code_metrics": {
        "distinct_session_connector_used_count": 0
      },
      "connector_display_name": "connector_display_name",
      "connector_name": "connector_name",
      "cowork_metrics": {
        "distinct_session_connector_used_count": 0
      },
      "distinct_user_count": 0,
      "individual_auth_distinct_user_count": 0,
      "managed_auth_distinct_user_count": 0,
      "office_metrics": {
        "excel": {
          "distinct_session_connector_used_count": 0
        },
        "outlook": {
          "distinct_session_connector_used_count": 0
        },
        "powerpoint": {
          "distinct_session_connector_used_count": 0
        },
        "word": {
          "distinct_session_connector_used_count": 0
        }
      },
      "read_call_count": 0,
      "unclassified_call_count": 0,
      "write_call_count": 0,
      "chat_cowork_unified_metrics": {
        "chat": {
          "distinct_conversation_connector_used_count": 0
        },
        "sessions": {
          "distinct_session_connector_used_count": 0
        }
      },
      "product": "product",
      "rbac_group_id": "rbac_group_id",
      "rbac_group_name": "rbac_group_name",
      "user_id": "user_id"
    }
  ],
  "next_page": "next_page"
}
```

## Organization › Analytics › Plugins

### Get Plugin Usage

**GET** `/v1/organizations/analytics/plugins`

Get per-plugin install + invocation usage for a given day, with pagination.

Returns plugin usage metrics for the organization across Claude Code,
Cowork, and Chat and Cowork unified (Cowork's features inside claude.ai
chat), sorted by plugin name. The `plugin_name` value `third-party` is an
aggregate bucket, not a plugin: it collects plugin activity, from any
surface, for which the reporting client did not provide a plugin name — so
an organization's own plugins can contribute both to their own named rows
and to this bucket.

The `plugin_name` value `anthropic-skills` is usually not a plugin that
members installed. It collects use of skills that the Claude desktop app
adds to some of the Cowork and Claude Code sessions it runs, such as
Anthropic's built-in skills and skills enabled on a member's account.
Skills used in chat or in cloud sessions almost never add to this row. So
it can fall even when skill use does not, for example when work moves to
chat or cloud sessions after Chat and Cowork unified is turned on.

Skill use recorded without any plugin is in no `/plugins` row.
`third-party` does not collect it, because that row is for plugins whose
name was not provided. Outside those desktop sessions, this can include
skills enabled on a member's account. Use `/skills` to track skill use.

Use `group_by[]` to break usage out per member, per RBAC group, or per
product surface, and `filter[]` to scope results; the parameter
descriptions list the supported dimensions. Requires an API key with the
`read:analytics` scope. `starting_date` / `ending_date` select
range-rollup mode like `/skills`.

#### Query parameters

- `date: optional string`

  UTC date in YYYY-MM-DD format. The day to get plugin usage for. Data is typically available with a 1-day lag (varies by query; the error for a too-recent date names the latest available day) and may be revised by a few percent over the following days. No earlier than 2026-01-01.

  format: date

- `ending_date: optional string`

  UTC date in YYYY-MM-DD format. End of the date range (exclusive); only valid with `starting_date`. Data is typically available with a 1-day lag (varies by query; the error for a too-recent date names the latest available day), so this can be at most today — which is also the default when omitted, resolved once when the first page is served and reused for the rest of the pagination sequence. At most 366 days after `starting_date`.

  format: date

- `"filter[]": optional array of string`

  Filters as `dimension:value`, e.g. `filter[]=rbac_group_id:{id}`. Repeat the param for OR within a dimension and across dimensions for AND. Supported dimensions on this endpoint: `plugin_name`, `product`, `rbac_group_id`, `user_id`. Value forms: `plugin_name` matches case-insensitively; `product` is `chat_cowork_unified`, `claude_code`, or `cowork` (the only surfaces with plugin attribution); `rbac_group_id` takes the tagged id (`rbac_group_...`, as emitted in responses and by the spend-limits API) or a bare group UUID, and matches users who held the group at any point during each covered UTC day (time-of-usage attribution); `user_id` takes a tagged user id (`user_...`), as emitted in responses. An unsupported dimension returns 400. At most 100 entries. `chat_cowork_unified` is accepted as a `product` value only where Chat and Cowork unified is available.

  maxItems: 100

- `"group_by[]": optional array of BetaAnalyticsPluginGroupBy`

  Dimensions to break results out by (e.g. `group_by[]=user_id`). Supported on this endpoint: `product`, `rbac_group_id`, `user_id`. On this endpoint `product` takes the values `chat_cowork_unified`, `claude_code`, or `cowork` only (the surfaces with plugin attribution). Grouped rows carry the requested dimension values as additional fields and paginate like ungrouped responses via `next_page`; an unsupported dimension returns 400. `rbac_group_id` attributes a user to every group they held at any point during each covered UTC day, so grouped rows are not an exclusive partition and can sum above org-level totals. At most 100 entries.

  maxItems: 100

  - `"product"`

  - `"rbac_group_id"`

  - `"user_id"`

- `limit: optional number`

  Number of results per page (1-1000, default 100).

  minimum: 1, maximum: 1000

- `order: optional BetaAnalyticsOrder`

  Sort direction: `asc` or `desc`. Defaults to `asc` for the endpoint's sort column and to `desc` when `order_by` names a metric (a top-N ranking). Applies to `order_by`, or to the endpoint's default sort field when `order_by` is omitted.

  - `"asc"`

  - `"desc"`

- `order_by: optional string`

  Sort field. Supported on this endpoint: `plugin_name`, `distinct_user_count`, `install_count`, `invocation_count`. An unsupported value returns 400. The default is `plugin_name`. Sending it, or `order` without `order_by`, returns 400 if the request also has `group_by[]` or a filter on `product`, `rbac_group_id`, or `user_id`.

- `page: optional string`

  Opaque cursor from a previous response's `next_page` field.

- `starting_date: optional string`

  UTC date in YYYY-MM-DD format. Start of a date range (inclusive). Enables rollup mode: one row per entity aggregated over the whole range — addable counters are summed across days, and a distinct count is never summed where summing could double-count (a field's range value is recomputed exactly over the window, approximate with typical error under 2%, null, or — for the creation-event counts, whose per-day values cannot overlap — a per-day sum that is itself exact; each field's own description says which). Use either `date` or `starting_date`, not both. Data is typically available with a 1-day lag (varies by query; the error for a too-recent date names the latest available day) and may be revised by a few percent over the following days. No earlier than 2026-01-01.

  format: date

#### Headers

- `"anthropic-version": optional string`

  The version of the Claude API you want to use.

  Read more about versioning and our version history [here](https://platform.claude.com/docs/en/api/versioning?sdk=http).

#### Returns

- `data: array of BetaAnalyticsPluginActivity`

  - `claude_code_metrics: BetaAnalyticsPluginClaudeCodeMetrics`

    Claude Code activity metrics for a single plugin on a given day.

    - `distinct_session_plugin_used_count: number or null`

      Number of distinct Claude Code sessions in which the plugin was invoked. Null on aggregated rows where a distinct count cannot be computed.

  - `cowork_metrics: BetaAnalyticsPluginCoworkMetrics`

    Cowork activity metrics for a single plugin on a given day.

    - `distinct_session_plugin_used_count: number or null`

      Number of distinct Cowork sessions in which the plugin was invoked. Null on aggregated rows where a distinct count cannot be computed.

  - `distinct_user_count: number`

    Number of distinct users with recorded install or invocation activity for the plugin on the requested day (install-only users count), or, in date-range mode, over the requested window — recomputed as an exact distinct count over the window, never a sum of per-day values.

  - `install_count: number or null`

    Number of distinct users who installed the plugin on the requested day, or, in date-range mode, over the requested window — recomputed as an exact distinct count over the window, never a sum of per-day values.

  - `invocation_count: number`

    Number of plugin invocations on the requested day

  - `organization_plugin_id: string or null`

    ID of the organization's own plugin that matches this row, or null if there's no match or the ID is unknown. The Plugins API uses the same ID. Usage reported for this ID may include other plugins with the same name. A future API version will move this ID to `plugin_id`.

  - `plugin_id: string or null`

    Same as `qualified_plugin_name`. A future API version will return the plugin's ID here instead.

  - `plugin_name: string`

    Name of the plugin

  - `qualified_plugin_name: string or null`

    Plugin and marketplace name (e.g. `serena@claude-plugins-official`). Null if it isn't known.

  - `chat_cowork_unified_metrics: optional BetaAnalyticsPluginChatCoworkUnifiedMetrics or null`

    Plugin use recorded while members had Chat and Cowork unified (Cowork's features inside claude.ai chat) turned on. A count is null in date-range mode where it cannot be computed. Omitted from the response where Chat and Cowork unified is not available.

    - `distinct_session_plugin_used_count: number or null`

      Same measure as `cowork_metrics.distinct_session_plugin_used_count`, for activity recorded while members had Chat and Cowork unified turned on. Null on aggregated rows where a distinct count cannot be computed.

  - `product: optional string or null`

    Product that produced this row's activity: one of `chat`, `claude_code`, `cowork`, `office_agent`, or `chat_cowork_unified` (Chat and Cowork unified). These are the canonical Cost & Usage product names; an `office_agent` row's per-surface breakdown is in its `office_metrics`. On `/plugins` only `cowork`, `claude_code` and `chat_cowork_unified` occur (the only surfaces with plugin attribution); on `/artifacts` only `chat`, `claude_code`, `cowork` and `chat_cowork_unified` occur (the surfaces that create artifacts); `/apps/chat/projects` does not support the product dimension (a `product` entry in `group_by[]` or `filter[]` there is rejected). Present only when the request grouped by `product`.

  - `rbac_group_id: optional string or null`

    Tagged RBAC group identifier (`rbac_group_...`), matching the spend-limits API spelling. Present only when the request grouped by `rbac_group_id`.

  - `rbac_group_name: optional string or null`

    Resolved RBAC group display name, alongside `rbac_group_id` when name resolution is available. Null if the group has been deleted or its name could not be resolved; `rbac_group_id` remains the stable key.

  - `user_id: optional string or null`

    Tagged user identifier (e.g. `user_...`). Present only when the request grouped by `user_id`.

- `next_page: string or null`

  Opaque cursor for the next page, or null if no more results

#### Example

```bash
curl https://api.anthropic.com/v1/organizations/analytics/plugins \
    -H 'anthropic-version: 2026-10-21' \
    -H "Authorization: Bearer $ANTHROPIC_API_KEY"
```

##### Response (200)

```json
{
  "data": [
    {
      "claude_code_metrics": {
        "distinct_session_plugin_used_count": 0
      },
      "cowork_metrics": {
        "distinct_session_plugin_used_count": 0
      },
      "distinct_user_count": 0,
      "install_count": 0,
      "invocation_count": 0,
      "organization_plugin_id": "organization_plugin_id",
      "plugin_id": "plugin_id",
      "plugin_name": "plugin_name",
      "qualified_plugin_name": "qualified_plugin_name",
      "chat_cowork_unified_metrics": {
        "distinct_session_plugin_used_count": 0
      },
      "product": "product",
      "rbac_group_id": "rbac_group_id",
      "rbac_group_name": "rbac_group_name",
      "user_id": "user_id"
    }
  ],
  "next_page": "next_page"
}
```

## Organization › Analytics › Skills

### Get Skill Usage

**GET** `/v1/organizations/analytics/skills`

Get per-skill usage for a given day, with cursor-based pagination.

Returns skill usage metrics for the organization, sorted by skill name.
Use `group_by[]` to break usage out per member, per RBAC group, or per
product surface, and `filter[]` to scope results; the parameter
descriptions list the supported dimensions. Available to organizations
on a Claude Enterprise plan. Requires an API key with the
`read:analytics` scope.

#### Query parameters

- `date: optional string`

  UTC date in YYYY-MM-DD format. The day to get skill usage for. Data is typically available with a 1-day lag (varies by query; the error for a too-recent date names the latest available day) and may be revised by a few percent over the following days. No earlier than 2026-01-01.

  format: date

- `ending_date: optional string`

  UTC date in YYYY-MM-DD format. End of the date range (exclusive); only valid with `starting_date`. Data is typically available with a 1-day lag (varies by query; the error for a too-recent date names the latest available day), so this can be at most today — which is also the default when omitted, resolved once when the first page is served and reused for the rest of the pagination sequence. At most 366 days after `starting_date`.

  format: date

- `"filter[]": optional array of string`

  Filters as `dimension:value`, e.g. `filter[]=rbac_group_id:{id}`. Repeat the param for OR within a dimension and across dimensions for AND. Supported dimensions on this endpoint: `product`, `rbac_group_id`, `share_status`, `skill_name`, `user_id`. Value forms: `product` is one of `chat_cowork_unified`, `chat`, `claude_code`, `cowork`, or `office_agent`; `rbac_group_id` takes the tagged id (`rbac_group_...`, as emitted in responses and by the spend-limits API) or a bare group UUID, and matches users who held the group at any point during each covered UTC day (time-of-usage attribution); `share_status` is one of `organization`, `private`, or `public`; `skill_name` matches case-insensitively; `user_id` takes a tagged user id (`user_...`), as emitted in responses. An unsupported dimension returns 400. At most 100 entries. `chat_cowork_unified` is accepted as a `product` value only where Chat and Cowork unified is available.

  maxItems: 100

- `"group_by[]": optional array of BetaAnalyticsSkillGroupBy`

  Dimensions to break results out by (e.g. `group_by[]=user_id`). Supported on this endpoint: `product`, `rbac_group_id`, `user_id`. Grouped rows carry the requested dimension values as additional fields and paginate like ungrouped responses via `next_page`; an unsupported dimension returns 400. `rbac_group_id` attributes a user to every group they held at any point during each covered UTC day, so grouped rows are not an exclusive partition and can sum above org-level totals. At most 100 entries.

  maxItems: 100

  - `"product"`

  - `"rbac_group_id"`

  - `"user_id"`

- `limit: optional number`

  Number of results per page (1-1000, default 100).

  minimum: 1, maximum: 1000

- `order: optional BetaAnalyticsOrder`

  Sort direction: `asc` or `desc`. Defaults to `asc` for the endpoint's sort column and to `desc` when `order_by` names a metric (a top-N ranking). Applies to `order_by`, or to the endpoint's default sort field when `order_by` is omitted.

  - `"asc"`

  - `"desc"`

- `order_by: optional string`

  Sort field. Supported on this endpoint: `skill_name`, `attributed_list_price`, `distinct_user_count`, `estimated_overage_spend`, `invocation_count`. An unsupported value returns 400. The default is `skill_name`. Sending it, or `order` without `order_by`, returns 400 if the request also has `group_by[]` or a filter on `product`, `rbac_group_id`, or `user_id`.

- `page: optional string`

  Opaque cursor from a previous response's `next_page` field.

- `starting_date: optional string`

  UTC date in YYYY-MM-DD format. Start of a date range (inclusive). Enables rollup mode: one row per entity aggregated over the whole range — addable counters are summed across days, and a distinct count is never summed where summing could double-count (a field's range value is recomputed exactly over the window, approximate with typical error under 2%, null, or — for the creation-event counts, whose per-day values cannot overlap — a per-day sum that is itself exact; each field's own description says which). Use either `date` or `starting_date`, not both. Data is typically available with a 1-day lag (varies by query; the error for a too-recent date names the latest available day) and may be revised by a few percent over the following days. No earlier than 2026-01-01.

  format: date

#### Headers

- `"anthropic-version": optional string`

  The version of the Claude API you want to use.

  Read more about versioning and our version history [here](https://platform.claude.com/docs/en/api/versioning?sdk=http).

#### Returns

- `data: array of BetaAnalyticsSkillActivity`

  - `attributed_list_price: string or null`

    List-price (rate-card) value of the member requests attributed to this skill, as a decimal string in the minor unit of `currency` (cents for USD), from Claude Code, Cowork, and Office Agent request-level attribution — the value of requests that involved the skill, not the skill's incremental cost. Unlike `estimated_overage_spend` this reflects usage value regardless of how it was funded — seat-covered usage counts — but it is undiscounted and does not tie to billed spend or the organization's spend reporting. claude.ai chat usage carries no request-level attribution and contributes nothing: the field is null on `chat` product rows and on `office_agent` product cuts dated before 2026-06-18 (the Office Agent attribution data-start), and on ungrouped rows it covers the Claude Code + Cowork + Office Agent share only (null when no attributable usage exists). Also null under the same conditions as `estimated_overage_spend` (spend reporting not enabled for this organization, `office_agent` product cuts before the 2026-06-18 data-start). "0" means attributable usage existed but none was attributed to this skill. Addable across days: date-range rollup mode returns the window's sum. On `group_by[]` and `filter[]` shapes both amounts can total below the ungrouped value for the same skill over the same date or range: spend attributed to a member–skill pair with no counted usage on that day is excluded from those cuts.

  - `chat_metrics: BetaAnalyticsSkillChatMetrics`

    Claude.ai activity metrics for a single skill on a given day.

    - `distinct_conversation_skill_used_count: number or null`

      Number of distinct conversations in which the skill was used. A skill counts as used only when it is explicitly activated — the model (or the user, via the skill's slash command) invokes it, reading its instructions into context as part of that activation. Skills that are merely installed or listed as available, or whose content reaches the context without an activation (preloaded, hook-injected, or read as a plain file), are not counted. Approximate (typical error <2%) in date-range mode. Null on aggregated rows where a distinct count cannot be computed.

  - `claude_code_metrics: BetaAnalyticsSkillClaudeCodeMetrics`

    Claude Code activity metrics for a single skill on a given day.

    - `distinct_session_skill_used_count: number or null`

      Number of distinct Claude Code sessions in which the skill was used. A skill counts as used only when it is explicitly activated — the model (or the user, via the skill's slash command) invokes it, reading its instructions into context as part of that activation. Skills that are merely installed or listed as available, or whose content reaches the context without an activation (preloaded, hook-injected, or read as a plain file), are not counted. Approximate (typical error <2%) in date-range mode. Null on aggregated rows where a distinct count cannot be computed.

  - `cowork_metrics: BetaAnalyticsSkillCoworkMetrics`

    Cowork activity metrics for a single skill on a given day.

    - `distinct_session_skill_used_count: number or null`

      Number of distinct Cowork sessions in which the skill was used. A skill counts as used only when it is explicitly activated — the model (or the user, via the skill's slash command) invokes it, reading its instructions into context as part of that activation. Skills that are merely installed or listed as available, or whose content reaches the context without an activation (preloaded, hook-injected, or read as a plain file), are not counted. Approximate (typical error <2%) in date-range mode. Null on aggregated rows where a distinct count cannot be computed.

  - `currency: string or null`

    Currency for this row's monetary fields (`estimated_overage_spend` and `attributed_list_price`), as an uppercase ISO-4217 code. Always "USD" when either amount is populated; null whenever both amounts are null.

  - `distinct_user_count: number`

    Number of distinct users who used the skill on the requested day, or, in date-range mode, over the requested window — recomputed as an exact distinct count over the window, never a sum of per-day values. A skill counts as used only when it is explicitly activated — the model (or the user, via the skill's slash command) invokes it, reading its instructions into context as part of that activation. Skills that are merely installed or listed as available, or whose content reaches the context without an activation (preloaded, hook-injected, or read as a plain file), are not counted.

  - `enable_count: number or null`

    Distinct accounts that enabled this skill on the requested day (claude.ai only — the skill analog of plugin `install_count`). The count is org-wide: null when enable reporting is not enabled for this organization, or when the request scopes to `user_id` / `rbac_group_id` / `product` via `group_by[]` or `filter[]` (an org-wide count would be misleading on per-cut rows). A distinct count, not an event count: summing across days double-counts members who enable the skill on more than one day, so it is also null in date-range rollup mode (`starting_date`/`ending_date`).

  - `estimated_overage_spend: string or null`

    Estimated overage spend attributed to this skill, as a decimal string in the minor unit of `currency` (cents for USD; "1250" is $12.50, fractional cents possible) — an allocation of each member's daily post-discount, pre-credit metered overage spend (the same cost basis as the organization's spend reporting and the Cost & Usage API, so per-skill figures are directly comparable; spend with no skill attribution — including any member-day without skill invocations — is not represented, so skill rows sum to at most those totals) across the skills the member used. Overage only: usage covered by included seat allowances bills nothing and allocates $0 here — see `attributed_list_price` for the funding-independent usage-value companion. Claude Code, Cowork, and Office Agent spend use request-level skill attribution; claude.ai chat spend is approximated proportionally to skill-invoking messages. An estimate, not a billing number — and the cost of the requests/messages that involved the skill, not the skill's incremental cost (the same request would still have cost something without the skill active). "0" means no overage spend was attributed; null when spend reporting is not enabled for this organization, on `office_agent` product cuts dated before 2026-06-18 (the Office Agent attribution data-start). Addable across days: date-range rollup mode (`starting_date`/`ending_date`) returns the window's sum. With `group_by[]=user_id` each row carries the user's own attributed spend. On `group_by[]` and `filter[]` shapes both amounts can total below the ungrouped value for the same skill over the same date or range: spend attributed to a member–skill pair with no counted usage on that day is excluded from those cuts.

  - `invocation_count: number or null`

    Total number of times this skill was invoked on the requested day (the skill analog of plugin `invocation_count`). Unlike `distinct_user_count` — which answers '\# of users' — this is the true '# of uses'. A skill counts as used only when it is explicitly activated — the model (or the user, via the skill's slash command) invokes it, reading its instructions into context as part of that activation. Skills that are merely installed or listed as available, or whose content reaches the context without an activation (preloaded, hook-injected, or read as a plain file), are not counted. Null when invocation reporting is not enabled for this organization. Sum across a date range for total uses in the window — date-range rollup mode (`starting_date`/`ending_date`) returns this sum directly.

  - `office_metrics: BetaAnalyticsSkillOfficeMetrics`

    Office Agent activity metrics for a single skill on a given day, broken out by Office product.

    - `excel: BetaAnalyticsSkillOfficeProductMetrics`

      Office Agent activity metrics for a single skill on a given day within one Office product.

      - `distinct_session_skill_used_count: number or null`

        Number of distinct Office Agent sessions in which the skill was used. A skill counts as used only when it is explicitly activated — the model (or the user, via the skill's slash command) invokes it, reading its instructions into context as part of that activation. Skills that are merely installed or listed as available, or whose content reaches the context without an activation (preloaded, hook-injected, or read as a plain file), are not counted. Approximate (typical error <2%) in date-range mode. Null on aggregated rows where a distinct count cannot be computed.

    - `outlook: BetaAnalyticsSkillOfficeProductMetrics`

      Office Agent activity metrics for a single skill on a given day within one Office product.

    - `powerpoint: BetaAnalyticsSkillOfficeProductMetrics`

      Office Agent activity metrics for a single skill on a given day within one Office product.

    - `word: BetaAnalyticsSkillOfficeProductMetrics`

      Office Agent activity metrics for a single skill on a given day within one Office product.

  - `plugin_id: string or null`

    ID of the plugin that the skill came from, as the Plugins API returns it. Null if that isn't known, and for Anthropic's plugins.

  - `share_status: "organization" or "private" or "public" or null`

    Skill share status (claude.ai only): one of `private`, `organization`, or `public`. Null for skills used only in Claude Code or Office (no per-skill share-status concept) and when share-status reporting is not yet available for the organization. Filterable via `filter[]=share_status:{value}`.

    - `"organization"`

    - `"private"`

    - `"public"`

  - `skill_display_name: string or null`

    Human-readable display name for rows whose `skill_name` is an opaque skill id (user/organization skill types and plugin-delivered skills, whose user-defined names usage reports generally withhold). Organization-shared skills and skills delivered by the organization's own plugins (its plugin marketplaces and its library) resolve; plugin skill names are shown without their 'plugin:' prefix. The literal 'unknown' bucket row gets a fixed 'Unknown skill' label. For a member's own skill (private or personal-plugin) it is null, except when the skill's owner used it from Claude Code or Cowork in the requested period: then it shows the name that client reported at the time. Apart from that, the names of members' own skills are not disclosed to analytics-key holders. Also null for Anthropic-provided plugin skills (not resolved), for an organization skill or plugin whose name can no longer be found (for example, one since deleted), when `skill_name` is already a display name, or when display-name resolution is not enabled for this organization.

  - `skill_name: string`

    Name of the skill

  - `chat_cowork_unified_metrics: optional BetaAnalyticsSkillChatCoworkUnifiedMetrics or null`

    Skill use recorded while members had Chat and Cowork unified (Cowork's features inside claude.ai chat) turned on, split into chat conversations and Cowork sessions. A count is null in date-range mode where it cannot be computed. Omitted from the response where Chat and Cowork unified is not available.

    - `chat: BetaAnalyticsSkillChatCoworkUnifiedChatMetrics`

      A skill's use in chat conversations recorded while members had
      Chat and Cowork unified turned on.

      - `distinct_conversation_skill_used_count: number or null`

        Same measure as `chat_metrics.distinct_conversation_skill_used_count`, for activity recorded while members had Chat and Cowork unified turned on. Approximate (typical error <2%) in date-range mode. Null on aggregated rows where a distinct count cannot be computed.

    - `sessions: BetaAnalyticsSkillChatCoworkUnifiedSessionsMetrics`

      A skill's use in Cowork sessions recorded while members had Chat
      and Cowork unified turned on.

      - `distinct_session_skill_used_count: number or null`

        Same measure as `cowork_metrics.distinct_session_skill_used_count`, for activity recorded while members had Chat and Cowork unified turned on. Approximate (typical error <2%) in date-range mode. Null on aggregated rows where a distinct count cannot be computed.

  - `product: optional string or null`

    Product that produced this row's activity: one of `chat`, `claude_code`, `cowork`, `office_agent`, or `chat_cowork_unified` (Chat and Cowork unified). These are the canonical Cost & Usage product names; an `office_agent` row's per-surface breakdown is in its `office_metrics`. On `/plugins` only `cowork`, `claude_code` and `chat_cowork_unified` occur (the only surfaces with plugin attribution); on `/artifacts` only `chat`, `claude_code`, `cowork` and `chat_cowork_unified` occur (the surfaces that create artifacts); `/apps/chat/projects` does not support the product dimension (a `product` entry in `group_by[]` or `filter[]` there is rejected). Present only when the request grouped by `product`.

  - `rbac_group_id: optional string or null`

    Tagged RBAC group identifier (`rbac_group_...`), matching the spend-limits API spelling. Present only when the request grouped by `rbac_group_id`.

  - `rbac_group_name: optional string or null`

    Resolved RBAC group display name, alongside `rbac_group_id` when name resolution is available. Null if the group has been deleted or its name could not be resolved; `rbac_group_id` remains the stable key.

  - `user_id: optional string or null`

    Tagged user identifier (e.g. `user_...`). Present only when the request grouped by `user_id`.

- `next_page: string or null`

  Opaque cursor for the next page, or null if no more results

#### Example

```bash
curl https://api.anthropic.com/v1/organizations/analytics/skills \
    -H 'anthropic-version: 2026-10-21' \
    -H "Authorization: Bearer $ANTHROPIC_API_KEY"
```

##### Response (200)

```json
{
  "data": [
    {
      "attributed_list_price": "attributed_list_price",
      "chat_metrics": {
        "distinct_conversation_skill_used_count": 0
      },
      "claude_code_metrics": {
        "distinct_session_skill_used_count": 0
      },
      "cowork_metrics": {
        "distinct_session_skill_used_count": 0
      },
      "currency": "currency",
      "distinct_user_count": 0,
      "enable_count": 0,
      "estimated_overage_spend": "estimated_overage_spend",
      "invocation_count": 0,
      "office_metrics": {
        "excel": {
          "distinct_session_skill_used_count": 0
        },
        "outlook": {
          "distinct_session_skill_used_count": 0
        },
        "powerpoint": {
          "distinct_session_skill_used_count": 0
        },
        "word": {
          "distinct_session_skill_used_count": 0
        }
      },
      "plugin_id": "plugin_id",
      "share_status": "organization",
      "skill_display_name": "skill_display_name",
      "skill_name": "skill_name",
      "chat_cowork_unified_metrics": {
        "chat": {
          "distinct_conversation_skill_used_count": 0
        },
        "sessions": {
          "distinct_session_skill_used_count": 0
        }
      },
      "product": "product",
      "rbac_group_id": "rbac_group_id",
      "rbac_group_name": "rbac_group_name",
      "user_id": "user_id"
    }
  ],
  "next_page": "next_page"
}
```

## Organization › Analytics › Artifacts

### Get Artifact Activity

**GET** `/v1/organizations/analytics/artifacts`

Get artifact-creation activity for a given day, broken out by MIME type.

Returns the full (`artifact_type`, `is_shared`) cube for the organization;
`next_page` is null except for grouped queries, which paginate. The cube
can be broken out per product, per member, or per RBAC group via
`group_by[]`, and scoped via `filter[]`. Requires an API key with the
`read:analytics` scope.

#### Query parameters

- `date: string`

  UTC date in YYYY-MM-DD format. The day to get artifact activity for. Data is typically available with a 1-day lag (varies by query; the error for a too-recent date names the latest available day) and may be revised by a few percent over the following days. No earlier than 2026-01-01.

  format: date

- `"filter[]": optional array of string`

  Filters as `dimension:value`, e.g. `filter[]=rbac_group_id:{id}`. Repeat the param for OR within a dimension and across dimensions for AND. Supported dimensions on this endpoint: `artifact_type`, `is_shared`, `product`, `rbac_group_id`, `user_id`. Value forms: `artifact_type` is a canonical artifact MIME type (e.g. `text/markdown`) or `other`; `is_shared` is `true` or `false`; `product` is `chat_cowork_unified`, `chat`, `claude_code`, or `cowork` (the surfaces that create artifacts); `rbac_group_id` takes the tagged id (`rbac_group_...`, as emitted in responses and by the spend-limits API) or a bare group UUID, and matches users who held the group at any point during each covered UTC day (time-of-usage attribution); `user_id` takes a tagged user id (`user_...`), as emitted in responses. An unsupported dimension returns 400. At most 100 entries. `chat_cowork_unified` is accepted as a `product` value only where Chat and Cowork unified is available.

  maxItems: 100

- `"group_by[]": optional array of BetaAnalyticsArtifactGroupBy`

  Dimensions to break results out by: `product`, `user_id` and/or `rbac_group_id`. The ungrouped artifact-type cube is finite and returned in full; grouped queries multiply the cube and paginate via `next_page`. `product` takes the values `chat_cowork_unified`, `chat`, `claude_code`, or `cowork` (the surfaces that create artifacts). `rbac_group_id` attributes a user to every group they held at any point during the requested UTC day, so grouped rows are not an exclusive partition. At most 100 entries.

  maxItems: 100

  - `"product"`

  - `"rbac_group_id"`

  - `"user_id"`

- `limit: optional number`

  Maximum rows to return (1-1000, default 100). The ungrouped artifact-type cube is finite and returned in full; `limit` is the page size only when `group_by[]` multiplies the cube.

  minimum: 1, maximum: 1000

- `page: optional string`

  Opaque cursor from a previous response's `next_page` field. Only valid with `group_by[]` — the ungrouped cube is never paginated.

#### Headers

- `"anthropic-version": optional string`

  The version of the Claude API you want to use.

  Read more about versioning and our version history [here](https://platform.claude.com/docs/en/api/versioning?sdk=http).

#### Returns

- `data: array of BetaAnalyticsArtifactActivity`

  - `artifact_type: string`

    Canonical artifact MIME type (e.g. `text/markdown`, `application/vnd.ant.react`, `image/svg+xml`), or `other`. Claude Code and Cowork artifacts report as `text/html`.

  - `artifacts_created_count: number`

    Number of artifacts created in this bucket on the requested day

  - `distinct_user_count: number`

    Number of distinct users who created artifacts in this bucket on the requested day

  - `is_shared: boolean`

    Whether the artifacts in this bucket have ever been shared (a Claude Code / Cowork artifact is shared once anyone beyond its creator may open it: named members, the whole organization, or anyone with the link).

  - `published_artifacts_created_count: number`

    Number of those artifacts that have been published (for Claude Code / Cowork artifacts: open to anyone with the link); never exceeds `artifacts_created_count`

  - `product: optional string or null`

    Product that produced this row's activity: one of `chat`, `claude_code`, `cowork`, `office_agent`, or `chat_cowork_unified` (Chat and Cowork unified). These are the canonical Cost & Usage product names; an `office_agent` row's per-surface breakdown is in its `office_metrics`. On `/plugins` only `cowork`, `claude_code` and `chat_cowork_unified` occur (the only surfaces with plugin attribution); on `/artifacts` only `chat`, `claude_code`, `cowork` and `chat_cowork_unified` occur (the surfaces that create artifacts); `/apps/chat/projects` does not support the product dimension (a `product` entry in `group_by[]` or `filter[]` there is rejected). Present only when the request grouped by `product`.

  - `rbac_group_id: optional string or null`

    Tagged RBAC group identifier (`rbac_group_...`), matching the spend-limits API spelling. Present only when the request grouped by `rbac_group_id`.

  - `rbac_group_name: optional string or null`

    Resolved RBAC group display name, alongside `rbac_group_id` when name resolution is available. Null if the group has been deleted or its name could not be resolved; `rbac_group_id` remains the stable key.

  - `user_id: optional string or null`

    Tagged user identifier (e.g. `user_...`). Present only when the request grouped by `user_id`.

- `next_page: string or null`

  Cursor for the next page of a grouped query; always null for the ungrouped artifact-type cube, which is returned in full.

#### Example

```bash
curl -G https://api.anthropic.com/v1/organizations/analytics/artifacts \
    -H 'anthropic-version: 2026-10-21' \
    -H "Authorization: Bearer $ANTHROPIC_API_KEY" \
    -d 'date=2026-09-01'
```

##### Response (200)

```json
{
  "data": [
    {
      "artifact_type": "artifact_type",
      "artifacts_created_count": 0,
      "distinct_user_count": 0,
      "is_shared": true,
      "published_artifacts_created_count": 0,
      "product": "product",
      "rbac_group_id": "rbac_group_id",
      "rbac_group_name": "rbac_group_name",
      "user_id": "user_id"
    }
  ],
  "next_page": "next_page"
}
```

## Organization › Analytics › Usage

### Get Token Usage By Dimension

**GET** `/v1/organizations/analytics/usage`

Get token usage across a date range, broken out by dimension.

Returns one row per combination of the requested `group_by[]`
dimensions (and time bucket, when `time_bucket_width` is set) that has
usage in the range, ranked by the `order_by` metric or ordered by time
bucket; every combination is returned across pages. With no `group_by[]`
and no `time_bucket_width`, a single row aggregates the whole range.
Includes all usage, whether or not it is attributable to a seat user.
Requires an API key with the `read:analytics` scope, or an Admin API key.
This endpoint is in beta and is not available to organizations with HIPAA
readiness enabled: their API requests return a 400 error. A parent
organization's report across its child organizations leaves out the child
organizations that have HIPAA readiness enabled. If the parent has child
organizations and all of them have HIPAA readiness enabled, the request
returns a 400 error.

#### Query parameters

- `starting_at: string`

  Start of range, inclusive. RFC 3339 tz-aware. Must be no earlier than 2026-01-01T00:00:00Z and, on the first page, on a UTC day no more than 456 days before the current UTC day.

  format: date-time

- `"actor_ids[]": optional array of string`

  Filter to usage attributed to specific identities, by tagged ID: a `user_...`, `svac_...` (service account), or `apikey_...` ID. An `apikey_` entry matches only usage attributed to the key itself, not usage on that key attributed to a user or service account (use `api_key_ids[]` for every request a key authenticated). Federated identities have no tagged ID; select them with `actor_types[]`. Use `group_by[]=actor` to break out per-identity values.

  maxItems: 100

- `"actor_types[]": optional array of BetaAnalyticsActorType`

  Filter to usage attributed to specific kinds of identity. Use `group_by[]=actor_type` to break out per-kind values.

  maxItems: 100

  - `"api_actor"`

  - `"federated_actor"`

  - `"service_account_actor"`

  - `"user_actor"`

- `"agent_ids[]": optional array of string`

  Filter to usage incurred by sessions of specific Claude Managed Agents agents. Use `group_by[]=agent_id` to break out per-agent values.

  maxItems: 100

- `"api_key_ids[]": optional array of string`

  Filter to usage authenticated by specific API keys, by tagged API key ID (`apikey_...`), whichever identity the usage is attributed to. Include an empty entry (`api_key_ids[]=`) to also match usage that no API key authenticated. Use `group_by[]=api_key_id` to break out per-key values; usage without a key has a null `api_key_id`.

  maxItems: 100

- `"claude_project_ids[]": optional array of string`

  Filter to usage in specific claude.ai Projects, by Project ID (for example `claude_proj_...` or `chan_...`), matched exactly. Usage outside a Project never matches. Use `group_by[]=claude_project_id` to break out per-Project values.

  maxItems: 100

- `"claude_tag_categories[]": optional array of BetaAnalyticsClaudeTagCategory`

  Filter to Claude Tag (Claude in Slack) usage in specific spend categories. Usage with no category never matches. Use `group_by[]=claude_tag_category` to break out per-category values.

  maxItems: 100

  - `"dm"`

  - `"engaged"`

  - `"monitoring"`

  - `"proactive"`

  - `"scheduled"`

- `"claude_tag_user_ids[]": optional array of string`

  Filter to Claude Tag (Claude in Slack) usage attributed to specific Slack users, by Slack user ID (for example `U0123ABCDEF`), not claude.ai user ID. Usage that is not Claude Tag, and Claude Tag usage not attributed to a single user, never matches. Use `group_by[]=claude_tag_user_id` to break out per-user values.

  maxItems: 100

- `"context_windows[]": optional array of BetaAnalyticsContextWindow`

  Filter to specific context-window pricing tiers. Use `group_by[]=context_window` to break out per-tier values.

  maxItems: 100

  - `"0-200k"`

  - `"200k-1M"`

- `"deployment_ids[]": optional array of string`

  Filter to usage incurred by Claude Managed Agents sessions that specific deployments started. Use `group_by[]=deployment_id` to break out per-deployment values.

  maxItems: 100

- `ending_at: optional string`

  End of range, exclusive. Required when `time_bucket_width` is set. Without `time_bucket_width`, defaults to the earlier of now and `starting_at` + 31 days. The range may span at most 31 days. With `claude_project_id` or a tag in `group_by[]`, the limit can be lower and `ending_at` can be required: see the `claude_project_id` row field and `group_by[]`. A `starting_at` or `ending_at` in the last second of a minute, such as 23:59:59, counts as the start of the next minute.

  format: date-time

- `"environment_ids[]": optional array of string`

  Filter to usage incurred by Claude Managed Agents sessions that ran in specific environments. Use `group_by[]=environment_id` to break out per-environment values.

  maxItems: 100

- `exclude_deleted_users: optional boolean`

  If true, omit rows whose `actor` is a `user_actor` with `deleted: true`. Requires `group_by[]=actor`. Rows for other actor types, and rows whose `actor` is null, are always kept. A page may contain fewer than `limit` rows; use `has_more` and `next_page` to paginate as usual.

  default: false

- `"group_by[]": optional array of BetaAnalyticsUsageGroupBy or string`

  Dimensions to break usage out by (at most 5): one row per combination of their values with usage in the range (and per time bucket, when `time_bucket_width` is set), every combination returned across pages rather than a capped top set. When omitted, a single row aggregates the whole range. Also takes up to 5 claude.ai Project tags, as `tags.claude_project[<key>]`, such as `tags.claude_project[cost_code]`; these don't count toward the 5 dimensions. `tags.claude_apps[<key>]` tags work the same way, and the two kinds share the limit of 5. A `tags.claude_apps[<key>]` tag shows the chat or session's value for usage with no `claude_project_id`, and otherwise the Project's value. If the Project has no value for the key, it's null. A value set on a chat or session while it's in that Project may or may not count. With `time_bucket_width` "1h" or "1m", `group_by[]` takes only 1 tag. Grouping by a tag has the date-range limits given on the `claude_project_id` row field, and cannot be combined with `group_by[]=rbac_group_id` or the `rbac_group_ids[]` filter. For those date-range limits, one `tags.claude_apps[<key>]` key counts as grouping by Project. Beside `claude_project_id`, it needs daily buckets or none. Beside a Project tag or another `tags.claude_apps[<key>]` key, it counts as another dimension for those limits, though not toward the 5 dimensions. For a parent organization's API key, or where the organization can't use these tags, a request that groups by one gets a 400.

  maxItems: 100

  - `BetaAnalyticsUsageGroupBy = "actor" or "actor_type" or "agent_id" or 18 more`

    - `"actor"`

    - `"actor_type"`

    - `"agent_id"`

    - `"api_key_id"`

    - `"claude_project_id"`

    - `"claude_tag_category"`

    - `"claude_tag_user_id"`

    - `"context_window"`

    - `"deployment_id"`

    - `"environment_id"`

    - `"inference_geo"`

    - `"model"`

    - `"organization_id"`

    - `"product"`

    - `"rbac_group_id"`

    - `"service_tier"`

    - `"session_id"`

    - `"slack_channel_id"`

    - `"speed"`

    - `"user_profile_id"`

    - `"workspace_id"`

  - `string`

- `"inference_geos[]": optional array of BetaAnalyticsInferenceGeoFilter`

  Filter to specific inference regions. `not_available` matches rows where the region is unset. Use `group_by[]=inference_geo` to break out per-region values.

  maxItems: 100

  - `"global"`

  - `"not_available"`

  - `"us"`

- `limit: optional number`

  Number of rows per page (1-1000, default 20). `cost_type`/`token_type` fan-out rows (cost endpoint only) do not count toward this limit, so `data` can exceed it.

  default: 20, minimum: 1, maximum: 1000

- `"models[]": optional array of string`

  Models to include. Defaults to all models. Use `group_by[]=model` to break out per-model values.

  maxItems: 100

- `order: optional BetaAnalyticsUsageCostSortOrder`

  Sort direction of the `order_by` metric, or of the time buckets when `order_by` is `time` and `time_bucket_width` is set. Defaults to `desc`.

  - `"asc"`

  - `"desc"`

- `order_by: optional BetaAnalyticsUsageOrderBy`

  Row order. A metric ranks rows by that metric in the `order` direction. `time` orders rows by time bucket in the `order` direction (newest first by default) and, within a bucket, by `total_tokens`, highest first. `time` takes effect only with `time_bucket_width`; without it, `time` is the same as `total_tokens`. Defaults to `total_tokens`.

  - `"output_tokens"`

  - `"requests"`

  - `"time"`

  - `"total_tokens"`

  - `"uncached_input_tokens"`

- `"organization_ids[]": optional array of string`

  Filter a parent organization's report to specific child organizations, by organization UUID or `org_` ID; an ID that is not one of its child organizations matches nothing. The report leaves out child organizations with HIPAA readiness enabled, and naming one returns a 400 error. Requires an API key created at the parent organization level. Use `group_by[]=organization_id` to break out per-organization values.

  maxItems: 100

- `page: optional string`

  Opaque cursor from a previous response's `next_page` field.

- `"products[]": optional array of BetaAnalyticsUsageCostProductFilter`

  Product surfaces to include. Defaults to all products.

  maxItems: 100

  - `"chat"`

  - `"chat_cowork_unified"`

  - `"claude_code"`

  - `"claude_console"`

  - `"claude_design"`

  - `"claude_in_chrome"`

  - `"claude_meetings"`

  - `"claude_tag"`

  - `"cowork"`

  - `"managed_agents_api"`

  - `"message_batches_api"`

  - `"messages_api"`

  - `"office_agent"`

  - `"science"`

- `"rbac_group_ids[]": optional array of string`

  Filter to usage attributed to specific RBAC groups. Accepts tagged RBAC group IDs (`rbac_group_...`) or bare group UUIDs. A row matches when the user belonged to any of the listed groups on the (UTC) day the usage occurred; usage with no group attribution never matches.

  maxItems: 100

- `"service_tiers[]": optional array of BetaAnalyticsServiceTier`

  Filter to specific service tiers. Use `group_by[]=service_tier` to break out per-tier values.

  maxItems: 100

  - `"batch"`

  - `"flex"`

  - `"flex_discount"`

  - `"priority"`

  - `"priority_on_demand"`

  - `"standard"`

- `"session_ids[]": optional array of string`

  Filter to usage incurred by specific Claude Managed Agents sessions, by tagged session ID (`sesn_...`). Use `group_by[]=session_id` to break out per-session values.

  maxItems: 100

- `"slack_channel_ids[]": optional array of string`

  Filter to usage originating from specific Slack channels. Use `group_by[]=slack_channel_id` to break out per-channel values.

  maxItems: 100

- `"speeds[]": optional array of BetaAnalyticsSpeed`

  Filter to fast or standard inference mode. Use `group_by[]=speed` to break out per-mode values.

  maxItems: 100

  - `"fast"`

  - `"standard"`

- `tags: optional object`

  Filters by tag value. `tags[claude_project][cost_code][]=CC4410` matches the tags of the claude.ai Project the usage ran in. `tags[claude_apps][cost_code][]=CC4410` matches the value that `tags.claude_apps[cost_code]` shows in `group_by[]`. Values for one key combine with OR, and different keys combine with AND. An empty value matches usage with no value for that key. A request may hold at most 20 values across all keys. A filter's keys and values are part of the URL, so they can appear in request logs. For a parent organization's API key, or where the organization can't use these tags, a request with this filter gets a 400.

  - `claude_apps: optional map[array of string]`

  - `claude_project: optional map[array of string]`

- `time_bucket_width: optional BetaAnalyticsTimeBucketWidth`

  Time-bucket granularity. When set, rows are returned per time bucket (one per bucket and dimension combination with usage) and each row's `starting_at` and `ending_at` are that bucket's bounds; the time bucket counts toward `limit`. `ending_at` is required when `time_bucket_width` is set, and with `time_bucket_width="1m"` the range may span at most 24 hours, or 6 hours when `group_by[]` has `claude_project_id` or a tag. When omitted, each row aggregates the requested range with `starting_at` and `ending_at` each rounded down to the hour.

  - `"1d"`

  - `"1h"`

  - `"1m"`

- `"user_profile_ids[]": optional array of string`

  Filter to usage attributed to specific user profiles, by tagged user profile ID (`uprof_...`). Use `group_by[]=user_profile_id` to break out per-profile values.

  maxItems: 100

- `"workspace_ids[]": optional array of string`

  Filter to usage in specific workspaces, by tagged workspace ID (`wrkspc_...`). Use `group_by[]=workspace_id` to break out per-workspace values.

  maxItems: 100

#### Headers

- `"anthropic-version": optional string`

  The version of the Claude API you want to use.

  Read more about versioning and our version history [here](https://platform.claude.com/docs/en/api/versioning?sdk=http).

- `"anthropic-beta": array of AnthropicBeta`

  This endpoint is in beta: requests must send `analytics-usage-cost-2026-08-24` in this header.

  - `string`

  - `"computer-use-2024-10-22"`

  - `"computer-use-2025-01-24"`

  - `"output-128k-2025-02-19"`

  - `"mcp-client-2025-04-04"`

  - `"mcp-client-2025-11-20"`

  - `"dev-full-thinking-2025-05-14"`

  - `"interleaved-thinking-2025-05-14"`

  - `"code-execution-2025-05-22"`

  - `"context-1m-2025-08-07"`

  - `"context-management-2025-06-27"`

  - `"model-context-window-exceeded-2025-08-26"`

  - `"fast-mode-2026-02-01"`

  - `"output-300k-2026-03-24"`

  - `"user-profiles-2026-03-24"`

  - `"user-profiles-2026-08-18"`

  - `"user-profiles-2026-09-04"`

  - `"advisor-tool-2026-03-01"`

  - `"managed-agents-2026-04-01"`

  - `"dreaming-2026-04-21"`

  - `"thinking-token-count-2026-05-13"`

  - `"server-side-fallback-2026-06-01"`

  - `"server-side-fallback-2026-07-01"`

  - `"fallback-credit-2026-06-01"`

  - `"fallback-credit-2026-07-01"`

  - `"agent-memory-2026-07-22"`

  - `"mid-conversation-tool-changes-2026-07-01"`

  - `"compact-2026-01-12"`

  - `"computer-use-2025-11-24"`

  - `"mcp-tunnels-2026-06-22"`

  - `"structured-outputs-2025-11-13"`

  - `"task-budgets-2026-03-13"`

  - `"thinking-display-updates-2026-08-18"`

  - `"mid-conversation-output-config-2026-07-01"`

  - `"thinking-binding-controls-2026-08-01"`

  - `"mid-conversation-system-clear-at-2026-08-21"`

  - `"compact-2026-09-04"`

  - `"inline-tools-2026-09-15"`

  - `"mcp-client-2026-09-15"`

  - `"ce-plugins-2026-09-01"`

  - `"spend-limit-reads-2026-09-26"`

  - `"telemetry-destinations-2026-08-11"`

  - `"webhooks-2026-10-07"`

  - `"admin-user-sign-out-2026-10-08"`

  - `"message-threads-2026-08-12"`

  - `"analytics-usage-cost-2026-08-24"`

  - `"experimental-claude-tag-2026-10-21"`

  - `"admin-ip-allowlist-2026-10-22"`

  - `"ce-claude-code-managed-settings-2026-10-06"`

  - `"ce-connectors-2026-09-16"`

  - `"ce-project-tags-2026-10-09"`

  - `"efs-2026-10-01"`

  - `"google-managed-data-controls-2026-09-01"`

  - `"mcp-client-2026-11-21"`

  - `"platform-efs-attestation-2026-11-05"`

  - `"resumption-2026-10-08"`

  - `"thinking-display-titles-2026-12-01"`

  - `"user-profiles-billing-2026-10-01"`

#### Returns

- `data: array of BetaAnalyticsUsageItem`

  Rows for this page, in the order set by `order_by` and `order`: one per combination of the `group_by[]` dimensions (and per time bucket, when `time_bucket_width` is set) with usage or cost in the range, or a single row when neither is set. Rows split out by `cost_type` or `token_type` (cost endpoint only) stay adjacent and are ranked as one unit.

  - `ending_at: string`

    End of the period this row covers (exclusive), as an RFC 3339 UTC timestamp: the end of the row's time bucket when a time-bucket width is set; otherwise the requested `ending_at` (or, when omitted, the earlier of now and `starting_at` plus 31 days) rounded down to the hour, because without a time bucket the report covers whole hours.

    format: date-time

  - `group: BetaAnalyticsUsageGroup`

    The dimension values this row's usage is broken out by.

    - `actor: BetaAnalyticsActor or null`

      The identity the usage is attributed to: the user if one is attributed, else the service account, else the federated (cloud-platform) identity, else the API key. Populated only when `actor` is in `group_by[]`; null for usage with no attributable identity, and for users' and federated identities' usage when the reader is a member who can see only some workspaces. Distinct identities the server cannot render also read null, each as its own row.

      - `BetaAnalyticsReportUserActor object`

        - `type: "user_actor"`

          Actor type. Always `"user_actor"`.

        - `deleted: boolean`

          True when the account has been deleted, or when the user is no longer a member of the organization or its associated organizations (for example, their membership was removed or they were deprovisioned via your identity provider). `email_address` and `name` follow the rules described on those fields. The `user_id` is still populated for reconciliation.

        - `email_address: string or null`

          The user's current email address, including for most users who are no longer members of the organization. Null when the account has been deleted and for system-minted service accounts. Can also be withheld (null) for a user who is no longer a member.

        - `name: string or null`

          The user's current full name. `"Deleted User"` when the account has been deleted, or when the user is no longer a member and the organization hides removed users' names. Otherwise null when the user has not set one, or when `email_address` is withheld.

        - `user_id: string`

          Tagged user ID.

      - `BetaAnalyticsServiceAccountActor object`

        - `type: "service_account_actor"`

        - `service_account_id: string`

          Tagged service account ID.

      - `BetaAnalyticsFederatedActor object`

        - `type: "federated_actor"`

        - `provider: BetaAnalyticsFederatedActorProvider`

          The trusted provider that asserted the caller's identity.

          - `BetaAnalyticsFederatedActorAWSProvider object`

            - `type: "aws"`

            - `account_id: string`

              The AWS account the organization is bound to.

            - `signed_principal: string`

              The AWS-signed ARN of the IAM principal that made the requests.

          - `BetaAnalyticsFederatedActorAzureProvider object`

            - `type: "azure"`

            - `subscription_id: string`

              The Azure subscription the organization is bound to.

          - `BetaAnalyticsFederatedActorGCPProvider object`

            - `type: "gcp"`

            - `project_number: string`

              The Google Cloud project the organization is bound to.

          - `BetaAnalyticsFederatedActorOIDCProvider object`

            - `type: "oidc"`

            - `issuer: string or null`

              The federation issuer's URL.

        - `subject: string or null`

          The provider's identifier for the caller: on `aws`, the IAM principal ARN (one role is one actor across its sessions); on `gcp`, the caller's IAM principal identifier as Google Cloud reports it, such as `serviceAccount:<email>`, `user:<email>`, or a `principal://...` URI.

      - `BetaAnalyticsAPIActor object`

        - `type: "api_actor"`

        - `api_key_id: string`

          Tagged API key ID.

    - `actor_type: BetaAnalyticsActorType or null`

      Kind of identity the usage is attributed to; matches `actor.type` when `actor` is set. Populated only when `actor_type` is in `group_by[]`.

      - `"api_actor"`

      - `"federated_actor"`

      - `"service_account_actor"`

      - `"user_actor"`

    - `agent_id: string or null`

      Claude Managed Agents agent whose session incurred the usage. Populated only when `agent_id` is in `group_by[]`; null for usage outside a managed session.

    - `api_key_id: string or null`

      API key that authenticated the requests, as a tagged API key ID, whichever identity `actor` resolves to. Populated only when `api_key_id` is in `group_by[]`; null for usage not authenticated by an API key.

    - `claude_project_id: string or null`

      claude.ai Project the usage ran in, as its Project ID (for example `claude_proj_...` or `chan_...`), never the Project name. Claude Enterprise organizations only: where the organization can't use this dimension, a request that groups or filters by it gets a 400. Null unless `claude_project_id` is in `group_by[]`; also null for usage outside a Project, for products that do not record a Project, for most usage from before Project IDs were captured, and for some usage that had no Project assigned when it ran. Grouping by it cannot be combined with `group_by[]=rbac_group_id` or the `rbac_group_ids[]` filter. Grouped only by it, by Project tags, or by both (on `/cost`, `cost_type` and `token_type` don't count as other dimensions), the date range may span at most 3 days with `time_bucket_width` "1h" and at most 6 hours with "1m"; a parent organization's API key can group by it only with daily buckets or none, and can't group by a Project tag. Grouping by it or a Project tag with any other dimension needs daily buckets or none, an `ending_at`, and a date range of at most 3 days; a parent organization's API key can't group that way.

    - `claude_tag_category: BetaAnalyticsClaudeTagCategory or null`

      Claude Tag (Claude in Slack) spend category: `engaged` (a person addressed Claude in a channel or thread), `proactive` (Claude responded without being addressed), `scheduled` (a scheduled routine ran), `monitoring` (Claude watching a channel it was asked to monitor), or `dm` (direct messages with Claude). Populated only when `claude_tag_category` is in `group_by[]`; null for usage that is not Claude Tag. New categories may be added over time.

      - `"dm"`

      - `"engaged"`

      - `"monitoring"`

      - `"proactive"`

      - `"scheduled"`

    - `claude_tag_user_id: string or null`

      Slack user ID (for example `U0123ABCDEF`) of the member the Claude Tag (Claude in Slack) usage is attributed to, not a claude.ai user ID. Populated only when `claude_tag_user_id` is in `group_by[]`; null for usage that is not Claude Tag and for Claude Tag usage that is not attributed to a single user (for example `monitoring`, and `proactive` usage Claude initiated), so per-user rows can sum to less than the Claude Tag total. Cannot be combined with `group_by[]=rbac_group_id` or the `rbac_group_ids[]` filter.

    - `context_window: BetaAnalyticsContextWindow or null`

      Context-window pricing tier of the usage or cost. Null unless `context_window` is in `group_by[]`; it can also be null on grouped rows with no context-window tier, such as code execution.

      - `"0-200k"`

      - `"200k-1M"`

    - `deployment_id: string or null`

      Deployment that started the Claude Managed Agents session. Populated only when `deployment_id` is in `group_by[]`; null for usage outside a managed session and for sessions no deployment started.

    - `environment_id: string or null`

      Claude Managed Agents environment the session ran in. Populated only when `environment_id` is in `group_by[]`; null for usage outside a managed session.

    - `inference_geo: BetaAnalyticsUsageCostInferenceGeo or null`

      Inference region of the usage or cost. Null unless `inference_geo` is in `group_by[]`; it can also be null on grouped rows where the region is not set (the rows that `inference_geos[]=not_available` matches).

      - `"global"`

      - `"us"`

    - `model: string or null`

      Model that produced the usage or cost, as a model name in the form the `models[]` filter accepts (for example, `claude-opus-5-5`). Null unless `model` is in `group_by[]`; it can also be null on grouped rows whose usage or cost is not attributed to a specific model, such as code execution or some flat fees.

    - `organization_id: string or null`

      UUID of the child organization the usage belongs to, on a parent organization's report across its children. Null unless `organization_id` is in `group_by[]`.

    - `product: string or null`

      Product surface that produced the usage or cost. Null unless product is in `group_by[]`; it can also be null on grouped rows whose usage cannot be attributed to a known surface. Values include `chat`, `claude_code`, `cowork`, `office_agent`, `claude_in_chrome`, `claude_design`, `claude_tag`, `chat_cowork_unified`, `claude_meetings`, and `science`. `claude_tag` is Claude Tag, the Claude product in Slack. `chat_cowork_unified` is Chat and Cowork unified, Cowork's features inside claude.ai chat: chat and Cowork usage by a member who has it turned on is reported under this value instead of `chat` or `cowork`. It is accepted as a filter only where Chat and Cowork unified is available. `claude_meetings` is work that Claude Meetings runs for the organization rather than for a user account. Some of that work is reported under `claude_code` instead, including work from before the organization's reports began to show `claude_meetings`. Other Claude Meetings usage, such as Claude using a member's connectors in a meeting, is reported as a member's own usage and not under `claude_meetings`. `science` is Claude Science. Use of the Claude Science plugin in chat and Cowork can be reported under `chat`, `cowork`, or `chat_cowork_unified` instead. `cc_security_autopatch` is work that Claude Security runs for the organization. Some unattributed usage is reported as "other".

    - `rbac_group_id: string or null`

      RBAC group (team) the usage is attributed to, in the public tagged `rbac_group_...` spelling — the same spelling the activity resources use for this key, so the same team has one id across resources and it round-trips as an `rbac_group_ids[]` filter value. Populated only when `rbac_group_id` is in `group_by[]`. Any-membership semantics: a user in several groups contributes their full usage to each of those groups' rows, so the named-group rows overlap and their sum can exceed the org total. A null value is the single unassigned row: users in no group on that (UTC) day. For the true org total, run the same query without `group_by[]`.

    - `service_tier: BetaAnalyticsServiceTier or null`

      Service tier the usage was served at. Populated only when `service_tier` is in `group_by[]`; null for usage with no service tier (for example, code execution).

      - `"batch"`

      - `"flex"`

      - `"flex_discount"`

      - `"priority"`

      - `"priority_on_demand"`

      - `"standard"`

    - `session_id: string or null`

      Claude Managed Agents session that incurred the usage. Populated only when `session_id` is in `group_by[]`; null for usage outside a managed session.

    - `slack_channel_id: string or null`

      Slack channel the usage originated from. Populated only when `slack_channel_id` is in `group_by[]`; null for usage outside Slack, for some Claude Tag usage that has no channel recorded, and for usage recorded before channel attribution was enabled.

    - `speed: BetaAnalyticsSpeed or null`

      Inference speed mode of the usage or cost: `fast` or `standard`. Null unless `speed` is in `group_by[]`.

      - `"fast"`

      - `"standard"`

    - `tags: map[map[string]] or null`

      The row's value for each tag in `group_by[]`, under its namespace, as in `{"claude_project": {"cost_code": "CC4410"}}`. A value is null for usage with no value for that key. Keys match ignoring case, so a row's key can differ in case from the key you sent. Under `claude_apps`, a value that isn't one of the key's values shows as `anthropic:unknown:<id>`, where `<id>` is the value's ID, or as `anthropic:unknown` if it has no ID. You can filter on these labels. Null unless a tag is in `group_by[]`.

    - `user_profile_id: string or null`

      User profile the usage was attributed to, as a tagged `uprof_` ID. Populated only when `user_profile_id` is in `group_by[]`; null for usage that named no profile.

    - `workspace_id: string or null`

      Workspace the usage occurred in, as a tagged workspace ID, including a Claude Platform organization's default workspace. Populated only when `workspace_id` is in `group_by[]`; null for usage in a Claude Enterprise organization's default workspace, which is its only workspace.

  - `starting_at: string`

    Start of the period this row covers (inclusive), as an RFC 3339 UTC timestamp: the start of the row's time bucket when a time-bucket width is set, otherwise the requested `starting_at` rounded down to the hour.

    format: date-time

  - `usage: BetaAnalyticsUsageMetrics`

    Token usage for this row.

    - `cache_creation: BetaCacheCreation`

      The number of input tokens for cache creation.

      - `ephemeral_1h_input_tokens: number`

        The number of input tokens used to create the 1 hour cache entry.

        default: 0, minimum: 0

      - `ephemeral_5m_input_tokens: number`

        The number of input tokens used to create the 5 minute cache entry.

        default: 0, minimum: 0

    - `cache_read_input_tokens: number`

      The number of input tokens read from the cache.

    - `output_tokens: number`

      The number of output tokens generated.

    - `requests: number or null`

      Number of API requests in this row's scope. For sandbox / code-execution events, this counts execution spans rather than HTTP requests (these rows surface with `product: null`).

    - `server_tool_use: BetaAnalyticsServerToolUse`

      Server-side tool usage metrics.

      - `web_search_requests: number`

        The number of web search requests made.

    - `total_tokens: number`

      Total token count across all token types. This is the value the default `order_by` (`total_tokens`) sorts on.

    - `uncached_input_tokens: number`

      The number of uncached input tokens processed.

- `data_refreshed_at: string or null`

  RFC 3339 timestamp of the export this response was served from. Null when no export yet covers any part of the requested range, in which case `data` is empty. Data beyond this watermark is incomplete; for stable results, set `ending_at` to this value or earlier. Data is typically refreshed every 4 hours. Values can be revised as late events arrive and reconciliation runs, until about 7 days after the end of the calendar month the usage falls in; for example, values for October 1 can change until about November 7.

  format: date-time

- `has_more: boolean`

  Whether another page is available. When true, pass `next_page` as the `page` parameter to fetch it.

- `next_page: string or null`

  Opaque cursor for the next page, or null when `has_more` is false. Pass it as the `page` parameter, keeping the other parameters unchanged. A cursor can expire after the underlying data refreshes; the request then returns HTTP 410 and pagination must restart from the first page.

#### Errors

Any method can also return the general [HTTP errors](https://platform.claude.com/docs/en/api/errors?sdk=http).

Each code below is the value of `error.details.error_code` in the response body.

- `cmek_key_disabled` (HTTP status 400)

  The workspace's customer-managed encryption key is disabled or revoked. Re-enable the key, then retry.

#### Example

```bash
curl -G https://api.anthropic.com/v1/organizations/analytics/usage \
    -H 'anthropic-version: 2026-10-21' \
    -H 'anthropic-beta: analytics-usage-cost-2026-08-24' \
    -H "Authorization: Bearer $ANTHROPIC_API_KEY" \
    -d 'starting_at=2026-09-01T00:00:00Z'
```

##### Response (200)

```json
{
  "data": [
    {
      "ending_at": "2026-10-01T00:00:00Z",
      "group": {
        "actor": {
          "deleted": false,
          "email_address": "user@example.com",
          "name": "Jane Doe",
          "type": "user_actor",
          "user_id": "user_01WxYzAbCdEfGhJkMnPqRsTu"
        },
        "actor_type": "user_actor",
        "agent_id": "agent_01VHd3EAGJ6PLkP9LM7DDu3f",
        "api_key_id": "apikey_01BcDeFgHjKmNpQrStUvWxYz",
        "claude_project_id": "claude_proj_01Nm7PqRsTuVwXyZaBcDeFgH",
        "claude_tag_category": "dm",
        "claude_tag_user_id": "U0123ABCDEF",
        "context_window": "0-200k",
        "deployment_id": "depl_01JFC6ihzZHtAuyHsaENdJhY",
        "environment_id": "env_017oTjuGedHtjhJauVC5xGJD",
        "inference_geo": "global",
        "model": "claude-opus-5-5",
        "organization_id": "12345678-1234-5678-1234-567812345678",
        "product": "chat",
        "rbac_group_id": "rbac_group_012rppKaSVsmTo6NqRDXQXNF",
        "service_tier": "standard",
        "session_id": "sesn_0187kPDyNCwibNNvfaPEApCJ",
        "slack_channel_id": "C0123ABCDEF",
        "speed": "fast",
        "tags": {
          "foo": {
            "foo": "string"
          }
        },
        "user_profile_id": "uprof_01M33NeYUQK2WV9PpYcsPHLi",
        "workspace_id": "wrkspc_01AbCdEfGhJkLmNpQrStUvWx"
      },
      "starting_at": "2026-09-01T00:00:00Z",
      "usage": {
        "cache_creation": {
          "ephemeral_1h_input_tokens": 0,
          "ephemeral_5m_input_tokens": 0
        },
        "cache_read_input_tokens": 3200000,
        "output_tokens": 891000,
        "requests": 128,
        "server_tool_use": {
          "web_search_requests": 10
        },
        "total_tokens": 5375500,
        "uncached_input_tokens": 1284500
      }
    }
  ],
  "data_refreshed_at": "2026-10-01T04:02:11Z",
  "has_more": true,
  "next_page": "next_page"
}
```

#### Example (Claude Platform on AWS)

```bash
curl -G https://aws-external-anthropic.$AWS_REGION.api.aws/v1/organizations/analytics/usage \
    -H 'anthropic-version: 2026-10-21' \
    -H 'anthropic-beta: analytics-usage-cost-2026-08-24' \
    --aws-sigv4 "aws:amz:$AWS_REGION:aws-external-anthropic" \
    --user "$AWS_ACCESS_KEY_ID:$AWS_SECRET_ACCESS_KEY" \
    -H "x-amz-security-token: $AWS_SESSION_TOKEN" \
    -H "anthropic-workspace-id: $ANTHROPIC_AWS_WORKSPACE_ID" \
    -d 'starting_at=2026-09-01T00:00:00Z'
```

#### Example (Google Cloud, Anthropic managed)

```bash
curl -G https://claude.googleapis.com/v1/projects/$ANTHROPIC_GOOGLE_CLOUD_PROJECT/locations/global/claudeOrganization/invoke/v1/organizations/analytics/usage \
    -H 'anthropic-version: 2026-10-21' \
    -H 'anthropic-beta: analytics-usage-cost-2026-08-24' \
    -H "Authorization: Bearer $(gcloud auth application-default print-access-token)" \
    -d 'starting_at=2026-09-01T00:00:00Z'
```

## Organization › Analytics › Cost

### Get Cost By Dimension

**GET** `/v1/organizations/analytics/cost`

Get cost in USD across a date range, broken out by dimension.

Returns one row per combination of the requested `group_by[]`
dimensions (and time bucket, when `time_bucket_width` is set) that has
cost in the range, ranked by spend or ordered by time bucket; every
combination is returned across pages. With no `group_by[]` and no
`time_bucket_width`, a single row aggregates the whole range. Includes
all cost, whether or not it is attributable to a seat user. Requires an
API key with the `read:analytics` scope, or an Admin API key. This
endpoint is in beta and is not available to organizations with HIPAA
readiness enabled: their API requests return a 400 error. A parent
organization's report across its child organizations leaves out the child
organizations that have HIPAA readiness enabled. If the parent has child
organizations and all of them have HIPAA readiness enabled, the request
returns a 400 error.

#### Query parameters

- `starting_at: string`

  Start of range, inclusive. RFC 3339 tz-aware. Must be no earlier than 2026-01-01T00:00:00Z and, on the first page, on a UTC day no more than 456 days before the current UTC day.

  format: date-time

- `"actor_ids[]": optional array of string`

  Filter to usage attributed to specific identities, by tagged ID: a `user_...`, `svac_...` (service account), or `apikey_...` ID. An `apikey_` entry matches only usage attributed to the key itself, not usage on that key attributed to a user or service account (use `api_key_ids[]` for every request a key authenticated). Federated identities have no tagged ID; select them with `actor_types[]`. Use `group_by[]=actor` to break out per-identity values.

  maxItems: 100

- `"actor_types[]": optional array of BetaAnalyticsActorType`

  Filter to usage attributed to specific kinds of identity. Use `group_by[]=actor_type` to break out per-kind values.

  maxItems: 100

  - `"api_actor"`

  - `"federated_actor"`

  - `"service_account_actor"`

  - `"user_actor"`

- `"agent_ids[]": optional array of string`

  Filter to usage incurred by sessions of specific Claude Managed Agents agents. Use `group_by[]=agent_id` to break out per-agent values.

  maxItems: 100

- `"api_key_ids[]": optional array of string`

  Filter to usage authenticated by specific API keys, by tagged API key ID (`apikey_...`), whichever identity the usage is attributed to. Include an empty entry (`api_key_ids[]=`) to also match usage that no API key authenticated. Use `group_by[]=api_key_id` to break out per-key values; usage without a key has a null `api_key_id`.

  maxItems: 100

- `"claude_project_ids[]": optional array of string`

  Filter to usage in specific claude.ai Projects, by Project ID (for example `claude_proj_...` or `chan_...`), matched exactly. Usage outside a Project never matches. Use `group_by[]=claude_project_id` to break out per-Project values.

  maxItems: 100

- `"claude_tag_categories[]": optional array of BetaAnalyticsClaudeTagCategory`

  Filter to Claude Tag (Claude in Slack) usage in specific spend categories. Usage with no category never matches. Use `group_by[]=claude_tag_category` to break out per-category values.

  maxItems: 100

  - `"dm"`

  - `"engaged"`

  - `"monitoring"`

  - `"proactive"`

  - `"scheduled"`

- `"claude_tag_user_ids[]": optional array of string`

  Filter to Claude Tag (Claude in Slack) usage attributed to specific Slack users, by Slack user ID (for example `U0123ABCDEF`), not claude.ai user ID. Usage that is not Claude Tag, and Claude Tag usage not attributed to a single user, never matches. Use `group_by[]=claude_tag_user_id` to break out per-user values.

  maxItems: 100

- `"context_windows[]": optional array of BetaAnalyticsContextWindow`

  Filter to specific context-window pricing tiers. Use `group_by[]=context_window` to break out per-tier values.

  maxItems: 100

  - `"0-200k"`

  - `"200k-1M"`

- `"deployment_ids[]": optional array of string`

  Filter to usage incurred by Claude Managed Agents sessions that specific deployments started. Use `group_by[]=deployment_id` to break out per-deployment values.

  maxItems: 100

- `ending_at: optional string`

  End of range, exclusive. Required when `time_bucket_width` is set. Without `time_bucket_width`, defaults to the earlier of now and `starting_at` + 31 days. The range may span at most 31 days. With `claude_project_id` or a tag in `group_by[]`, the limit can be lower and `ending_at` can be required: see the `claude_project_id` row field and `group_by[]`. A `starting_at` or `ending_at` in the last second of a minute, such as 23:59:59, counts as the start of the next minute.

  format: date-time

- `"environment_ids[]": optional array of string`

  Filter to usage incurred by Claude Managed Agents sessions that ran in specific environments. Use `group_by[]=environment_id` to break out per-environment values.

  maxItems: 100

- `exclude_deleted_users: optional boolean`

  If true, omit rows whose `actor` is a `user_actor` with `deleted: true`. Requires `group_by[]=actor`. Rows for other actor types, and rows whose `actor` is null, are always kept. A page may contain fewer than `limit` rows; use `has_more` and `next_page` to paginate as usual.

  default: false

- `"group_by[]": optional array of BetaAnalyticsCostGroupBy or string`

  Dimensions to break cost out by (at most 5, not counting `cost_type` and `token_type`): one row per combination of their values with cost in the range (and per time bucket, when `time_bucket_width` is set), every combination returned across pages rather than a capped top set. `cost_type` and `token_type` do not count toward `limit`: `cost_type` returns one row per cost component (tokens, web search, code execution, and `session_usage`, Claude Managed Agents session time); `token_type` returns one row per token type, each with `cost_type: "tokens"`; combining both returns the per-token-type rows plus the web-search, code-execution and session-usage rows. When omitted, a single row aggregates the whole range. Also takes up to 5 claude.ai Project tags, as `tags.claude_project[<key>]`, such as `tags.claude_project[cost_code]`; these don't count toward the 5 dimensions. `tags.claude_apps[<key>]` tags work the same way, and the two kinds share the limit of 5. A `tags.claude_apps[<key>]` tag shows the chat or session's value for usage with no `claude_project_id`, and otherwise the Project's value. If the Project has no value for the key, it's null. A value set on a chat or session while it's in that Project may or may not count. With `time_bucket_width` "1h" or "1m", `group_by[]` takes only 1 tag. Grouping by a tag has the date-range limits given on the `claude_project_id` row field, and cannot be combined with `group_by[]=rbac_group_id` or the `rbac_group_ids[]` filter. For those date-range limits, one `tags.claude_apps[<key>]` key counts as grouping by Project. Beside `claude_project_id`, it needs daily buckets or none. Beside a Project tag or another `tags.claude_apps[<key>]` key, it counts as another dimension for those limits, though not toward the 5 dimensions. For a parent organization's API key, or where the organization can't use these tags, a request that groups by one gets a 400.

  maxItems: 100

  - `BetaAnalyticsCostGroupBy = "actor" or "actor_type" or "agent_id" or 20 more`

    - `"actor"`

    - `"actor_type"`

    - `"agent_id"`

    - `"api_key_id"`

    - `"claude_project_id"`

    - `"claude_tag_category"`

    - `"claude_tag_user_id"`

    - `"context_window"`

    - `"cost_type"`

    - `"deployment_id"`

    - `"environment_id"`

    - `"inference_geo"`

    - `"model"`

    - `"organization_id"`

    - `"product"`

    - `"rbac_group_id"`

    - `"service_tier"`

    - `"session_id"`

    - `"slack_channel_id"`

    - `"speed"`

    - `"token_type"`

    - `"user_profile_id"`

    - `"workspace_id"`

  - `string`

- `"inference_geos[]": optional array of BetaAnalyticsInferenceGeoFilter`

  Filter to specific inference regions. `not_available` matches rows where the region is unset. Use `group_by[]=inference_geo` to break out per-region values.

  maxItems: 100

  - `"global"`

  - `"not_available"`

  - `"us"`

- `limit: optional number`

  Number of rows per page (1-1000, default 20). `cost_type`/`token_type` fan-out rows (cost endpoint only) do not count toward this limit, so `data` can exceed it.

  default: 20, minimum: 1, maximum: 1000

- `"models[]": optional array of string`

  Models to include. Defaults to all models. Use `group_by[]=model` to break out per-model values.

  maxItems: 100

- `order: optional BetaAnalyticsUsageCostSortOrder`

  Sort direction of the `order_by` metric, or of the time buckets when `order_by` is `time` and `time_bucket_width` is set. Defaults to `desc`.

  - `"asc"`

  - `"desc"`

- `order_by: optional BetaAnalyticsCostOrderBy`

  Row order. A metric ranks rows by that metric in the `order` direction. `time` orders rows by time bucket in the `order` direction (newest first by default) and, within a bucket, by `amount`, highest first. `time` takes effect only with `time_bucket_width`; without it, `time` is the same as `amount`. Defaults to `amount`.

  - `"amount"`

  - `"list_amount"`

  - `"time"`

- `"organization_ids[]": optional array of string`

  Filter a parent organization's report to specific child organizations, by organization UUID or `org_` ID; an ID that is not one of its child organizations matches nothing. The report leaves out child organizations with HIPAA readiness enabled, and naming one returns a 400 error. Requires an API key created at the parent organization level. Use `group_by[]=organization_id` to break out per-organization values.

  maxItems: 100

- `page: optional string`

  Opaque cursor from a previous response's `next_page` field.

- `"products[]": optional array of BetaAnalyticsUsageCostProductFilter`

  Product surfaces to include. Defaults to all products.

  maxItems: 100

  - `"chat"`

  - `"chat_cowork_unified"`

  - `"claude_code"`

  - `"claude_console"`

  - `"claude_design"`

  - `"claude_in_chrome"`

  - `"claude_meetings"`

  - `"claude_tag"`

  - `"cowork"`

  - `"managed_agents_api"`

  - `"message_batches_api"`

  - `"messages_api"`

  - `"office_agent"`

  - `"science"`

- `"rbac_group_ids[]": optional array of string`

  Filter to usage attributed to specific RBAC groups. Accepts tagged RBAC group IDs (`rbac_group_...`) or bare group UUIDs. A row matches when the user belonged to any of the listed groups on the (UTC) day the usage occurred; usage with no group attribution never matches.

  maxItems: 100

- `"service_tiers[]": optional array of BetaAnalyticsServiceTier`

  Filter to specific service tiers. Use `group_by[]=service_tier` to break out per-tier values.

  maxItems: 100

  - `"batch"`

  - `"flex"`

  - `"flex_discount"`

  - `"priority"`

  - `"priority_on_demand"`

  - `"standard"`

- `"session_ids[]": optional array of string`

  Filter to usage incurred by specific Claude Managed Agents sessions, by tagged session ID (`sesn_...`). Use `group_by[]=session_id` to break out per-session values.

  maxItems: 100

- `"slack_channel_ids[]": optional array of string`

  Filter to usage originating from specific Slack channels. Use `group_by[]=slack_channel_id` to break out per-channel values.

  maxItems: 100

- `"speeds[]": optional array of BetaAnalyticsSpeed`

  Filter to fast or standard inference mode. Use `group_by[]=speed` to break out per-mode values.

  maxItems: 100

  - `"fast"`

  - `"standard"`

- `tags: optional object`

  Filters by tag value. `tags[claude_project][cost_code][]=CC4410` matches the tags of the claude.ai Project the usage ran in. `tags[claude_apps][cost_code][]=CC4410` matches the value that `tags.claude_apps[cost_code]` shows in `group_by[]`. Values for one key combine with OR, and different keys combine with AND. An empty value matches usage with no value for that key. A request may hold at most 20 values across all keys. A filter's keys and values are part of the URL, so they can appear in request logs. For a parent organization's API key, or where the organization can't use these tags, a request with this filter gets a 400.

  - `claude_apps: optional map[array of string]`

  - `claude_project: optional map[array of string]`

- `time_bucket_width: optional BetaAnalyticsTimeBucketWidth`

  Time-bucket granularity. When set, rows are returned per time bucket (one per bucket and dimension combination with usage) and each row's `starting_at` and `ending_at` are that bucket's bounds; the time bucket counts toward `limit`. `ending_at` is required when `time_bucket_width` is set, and with `time_bucket_width="1m"` the range may span at most 24 hours, or 6 hours when `group_by[]` has `claude_project_id` or a tag. When omitted, each row aggregates the requested range with `starting_at` and `ending_at` each rounded down to the hour.

  - `"1d"`

  - `"1h"`

  - `"1m"`

- `"user_profile_ids[]": optional array of string`

  Filter to usage attributed to specific user profiles, by tagged user profile ID (`uprof_...`). Use `group_by[]=user_profile_id` to break out per-profile values.

  maxItems: 100

- `"workspace_ids[]": optional array of string`

  Filter to usage in specific workspaces, by tagged workspace ID (`wrkspc_...`). Use `group_by[]=workspace_id` to break out per-workspace values.

  maxItems: 100

#### Headers

- `"anthropic-version": optional string`

  The version of the Claude API you want to use.

  Read more about versioning and our version history [here](https://platform.claude.com/docs/en/api/versioning?sdk=http).

- `"anthropic-beta": array of AnthropicBeta`

  This endpoint is in beta: requests must send `analytics-usage-cost-2026-08-24` in this header.

  - `string`

  - `"computer-use-2024-10-22"`

  - `"computer-use-2025-01-24"`

  - `"output-128k-2025-02-19"`

  - `"mcp-client-2025-04-04"`

  - `"mcp-client-2025-11-20"`

  - `"dev-full-thinking-2025-05-14"`

  - `"interleaved-thinking-2025-05-14"`

  - `"code-execution-2025-05-22"`

  - `"context-1m-2025-08-07"`

  - `"context-management-2025-06-27"`

  - `"model-context-window-exceeded-2025-08-26"`

  - `"fast-mode-2026-02-01"`

  - `"output-300k-2026-03-24"`

  - `"user-profiles-2026-03-24"`

  - `"user-profiles-2026-08-18"`

  - `"user-profiles-2026-09-04"`

  - `"advisor-tool-2026-03-01"`

  - `"managed-agents-2026-04-01"`

  - `"dreaming-2026-04-21"`

  - `"thinking-token-count-2026-05-13"`

  - `"server-side-fallback-2026-06-01"`

  - `"server-side-fallback-2026-07-01"`

  - `"fallback-credit-2026-06-01"`

  - `"fallback-credit-2026-07-01"`

  - `"agent-memory-2026-07-22"`

  - `"mid-conversation-tool-changes-2026-07-01"`

  - `"compact-2026-01-12"`

  - `"computer-use-2025-11-24"`

  - `"mcp-tunnels-2026-06-22"`

  - `"structured-outputs-2025-11-13"`

  - `"task-budgets-2026-03-13"`

  - `"thinking-display-updates-2026-08-18"`

  - `"mid-conversation-output-config-2026-07-01"`

  - `"thinking-binding-controls-2026-08-01"`

  - `"mid-conversation-system-clear-at-2026-08-21"`

  - `"compact-2026-09-04"`

  - `"inline-tools-2026-09-15"`

  - `"mcp-client-2026-09-15"`

  - `"ce-plugins-2026-09-01"`

  - `"spend-limit-reads-2026-09-26"`

  - `"telemetry-destinations-2026-08-11"`

  - `"webhooks-2026-10-07"`

  - `"admin-user-sign-out-2026-10-08"`

  - `"message-threads-2026-08-12"`

  - `"analytics-usage-cost-2026-08-24"`

  - `"experimental-claude-tag-2026-10-21"`

  - `"admin-ip-allowlist-2026-10-22"`

  - `"ce-claude-code-managed-settings-2026-10-06"`

  - `"ce-connectors-2026-09-16"`

  - `"ce-project-tags-2026-10-09"`

  - `"efs-2026-10-01"`

  - `"google-managed-data-controls-2026-09-01"`

  - `"mcp-client-2026-11-21"`

  - `"platform-efs-attestation-2026-11-05"`

  - `"resumption-2026-10-08"`

  - `"thinking-display-titles-2026-12-01"`

  - `"user-profiles-billing-2026-10-01"`

#### Returns

- `data: array of BetaAnalyticsCostItem`

  Rows for this page, in the order set by `order_by` and `order`: one per combination of the `group_by[]` dimensions (and per time bucket, when `time_bucket_width` is set) with usage or cost in the range, or a single row when neither is set. Rows split out by `cost_type` or `token_type` (cost endpoint only) stay adjacent and are ranked as one unit.

  - `cost: BetaAnalyticsCostMetrics`

    Cost for this row.

    - `amount: string`

      Amount (post-discount, pre-credit) in fractional cents (minor units).

    - `currency: string`

      Currency code for the cost amount. Currently always `"USD"`.

      default: USD

    - `list_amount: string`

      List-price amount (pre-discount) in fractional cents.

    - `requests: number or null`

      Number of API requests in this row's scope. Null when `group_by` includes `cost_type` or `token_type` (the count has no per-component attribution; read it from the ungrouped response). For sandbox / code-execution events, this counts execution spans rather than HTTP requests (these rows surface with `product: null`).

  - `ending_at: string`

    End of the period this row covers (exclusive), as an RFC 3339 UTC timestamp: the end of the row's time bucket when a time-bucket width is set; otherwise the requested `ending_at` (or, when omitted, the earlier of now and `starting_at` plus 31 days) rounded down to the hour, because without a time bucket the report covers whole hours.

    format: date-time

  - `group: BetaAnalyticsCostGroup`

    The dimension values this row's cost is broken out by.

    - `actor: BetaAnalyticsActor or null`

      The identity the usage is attributed to: the user if one is attributed, else the service account, else the federated (cloud-platform) identity, else the API key. Populated only when `actor` is in `group_by[]`; null for usage with no attributable identity, and for users' and federated identities' usage when the reader is a member who can see only some workspaces. Distinct identities the server cannot render also read null, each as its own row.

      - `BetaAnalyticsReportUserActor object`

        - `type: "user_actor"`

          Actor type. Always `"user_actor"`.

        - `deleted: boolean`

          True when the account has been deleted, or when the user is no longer a member of the organization or its associated organizations (for example, their membership was removed or they were deprovisioned via your identity provider). `email_address` and `name` follow the rules described on those fields. The `user_id` is still populated for reconciliation.

        - `email_address: string or null`

          The user's current email address, including for most users who are no longer members of the organization. Null when the account has been deleted and for system-minted service accounts. Can also be withheld (null) for a user who is no longer a member.

        - `name: string or null`

          The user's current full name. `"Deleted User"` when the account has been deleted, or when the user is no longer a member and the organization hides removed users' names. Otherwise null when the user has not set one, or when `email_address` is withheld.

        - `user_id: string`

          Tagged user ID.

      - `BetaAnalyticsServiceAccountActor object`

        - `type: "service_account_actor"`

        - `service_account_id: string`

          Tagged service account ID.

      - `BetaAnalyticsFederatedActor object`

        - `type: "federated_actor"`

        - `provider: BetaAnalyticsFederatedActorProvider`

          The trusted provider that asserted the caller's identity.

          - `BetaAnalyticsFederatedActorAWSProvider object`

            - `type: "aws"`

            - `account_id: string`

              The AWS account the organization is bound to.

            - `signed_principal: string`

              The AWS-signed ARN of the IAM principal that made the requests.

          - `BetaAnalyticsFederatedActorAzureProvider object`

            - `type: "azure"`

            - `subscription_id: string`

              The Azure subscription the organization is bound to.

          - `BetaAnalyticsFederatedActorGCPProvider object`

            - `type: "gcp"`

            - `project_number: string`

              The Google Cloud project the organization is bound to.

          - `BetaAnalyticsFederatedActorOIDCProvider object`

            - `type: "oidc"`

            - `issuer: string or null`

              The federation issuer's URL.

        - `subject: string or null`

          The provider's identifier for the caller: on `aws`, the IAM principal ARN (one role is one actor across its sessions); on `gcp`, the caller's IAM principal identifier as Google Cloud reports it, such as `serviceAccount:<email>`, `user:<email>`, or a `principal://...` URI.

      - `BetaAnalyticsAPIActor object`

        - `type: "api_actor"`

        - `api_key_id: string`

          Tagged API key ID.

    - `actor_type: BetaAnalyticsActorType or null`

      Kind of identity the usage is attributed to; matches `actor.type` when `actor` is set. Populated only when `actor_type` is in `group_by[]`.

      - `"api_actor"`

      - `"federated_actor"`

      - `"service_account_actor"`

      - `"user_actor"`

    - `agent_id: string or null`

      Claude Managed Agents agent whose session incurred the usage. Populated only when `agent_id` is in `group_by[]`; null for usage outside a managed session.

    - `api_key_id: string or null`

      API key that authenticated the requests, as a tagged API key ID, whichever identity `actor` resolves to. Populated only when `api_key_id` is in `group_by[]`; null for usage not authenticated by an API key.

    - `claude_project_id: string or null`

      claude.ai Project the usage ran in, as its Project ID (for example `claude_proj_...` or `chan_...`), never the Project name. Claude Enterprise organizations only: where the organization can't use this dimension, a request that groups or filters by it gets a 400. Null unless `claude_project_id` is in `group_by[]`; also null for usage outside a Project, for products that do not record a Project, for most usage from before Project IDs were captured, and for some usage that had no Project assigned when it ran. Grouping by it cannot be combined with `group_by[]=rbac_group_id` or the `rbac_group_ids[]` filter. Grouped only by it, by Project tags, or by both (on `/cost`, `cost_type` and `token_type` don't count as other dimensions), the date range may span at most 3 days with `time_bucket_width` "1h" and at most 6 hours with "1m"; a parent organization's API key can group by it only with daily buckets or none, and can't group by a Project tag. Grouping by it or a Project tag with any other dimension needs daily buckets or none, an `ending_at`, and a date range of at most 3 days; a parent organization's API key can't group that way.

    - `claude_tag_category: BetaAnalyticsClaudeTagCategory or null`

      Claude Tag (Claude in Slack) spend category: `engaged` (a person addressed Claude in a channel or thread), `proactive` (Claude responded without being addressed), `scheduled` (a scheduled routine ran), `monitoring` (Claude watching a channel it was asked to monitor), or `dm` (direct messages with Claude). Populated only when `claude_tag_category` is in `group_by[]`; null for usage that is not Claude Tag. New categories may be added over time.

      - `"dm"`

      - `"engaged"`

      - `"monitoring"`

      - `"proactive"`

      - `"scheduled"`

    - `claude_tag_user_id: string or null`

      Slack user ID (for example `U0123ABCDEF`) of the member the Claude Tag (Claude in Slack) usage is attributed to, not a claude.ai user ID. Populated only when `claude_tag_user_id` is in `group_by[]`; null for usage that is not Claude Tag and for Claude Tag usage that is not attributed to a single user (for example `monitoring`, and `proactive` usage Claude initiated), so per-user rows can sum to less than the Claude Tag total. Cannot be combined with `group_by[]=rbac_group_id` or the `rbac_group_ids[]` filter.

    - `context_window: BetaAnalyticsContextWindow or null`

      Context-window pricing tier of the usage or cost. Null unless `context_window` is in `group_by[]`; it can also be null on grouped rows with no context-window tier, such as code execution.

      - `"0-200k"`

      - `"200k-1M"`

    - `cost_type: BetaAnalyticsGroupedCostType or null`

      Cost component breakdown; null when returning the combined total.

      - `"code_execution"`

      - `"session_usage"`

      - `"tokens"`

      - `"web_search"`

    - `deployment_id: string or null`

      Deployment that started the Claude Managed Agents session. Populated only when `deployment_id` is in `group_by[]`; null for usage outside a managed session and for sessions no deployment started.

    - `environment_id: string or null`

      Claude Managed Agents environment the session ran in. Populated only when `environment_id` is in `group_by[]`; null for usage outside a managed session.

    - `inference_geo: BetaAnalyticsUsageCostInferenceGeo or null`

      Inference region of the usage or cost. Null unless `inference_geo` is in `group_by[]`; it can also be null on grouped rows where the region is not set (the rows that `inference_geos[]=not_available` matches).

      - `"global"`

      - `"us"`

    - `model: string or null`

      Model that produced the usage or cost, as a model name in the form the `models[]` filter accepts (for example, `claude-opus-5-5`). Null unless `model` is in `group_by[]`; it can also be null on grouped rows whose usage or cost is not attributed to a specific model, such as code execution or some flat fees.

    - `organization_id: string or null`

      UUID of the child organization the usage belongs to, on a parent organization's report across its children. Null unless `organization_id` is in `group_by[]`.

    - `product: string or null`

      Product surface that produced the usage or cost. Null unless product is in `group_by[]`; it can also be null on grouped rows whose usage cannot be attributed to a known surface. Values include `chat`, `claude_code`, `cowork`, `office_agent`, `claude_in_chrome`, `claude_design`, `claude_tag`, `chat_cowork_unified`, `claude_meetings`, and `science`. `claude_tag` is Claude Tag, the Claude product in Slack. `chat_cowork_unified` is Chat and Cowork unified, Cowork's features inside claude.ai chat: chat and Cowork usage by a member who has it turned on is reported under this value instead of `chat` or `cowork`. It is accepted as a filter only where Chat and Cowork unified is available. `claude_meetings` is work that Claude Meetings runs for the organization rather than for a user account. Some of that work is reported under `claude_code` instead, including work from before the organization's reports began to show `claude_meetings`. Other Claude Meetings usage, such as Claude using a member's connectors in a meeting, is reported as a member's own usage and not under `claude_meetings`. `science` is Claude Science. Use of the Claude Science plugin in chat and Cowork can be reported under `chat`, `cowork`, or `chat_cowork_unified` instead. `cc_security_autopatch` is work that Claude Security runs for the organization. Some unattributed usage is reported as "other".

    - `rbac_group_id: string or null`

      RBAC group (team) the usage is attributed to, in the public tagged `rbac_group_...` spelling — the same spelling the activity resources use for this key, so the same team has one id across resources and it round-trips as an `rbac_group_ids[]` filter value. Populated only when `rbac_group_id` is in `group_by[]`. Any-membership semantics: a user in several groups contributes their full usage to each of those groups' rows, so the named-group rows overlap and their sum can exceed the org total. A null value is the single unassigned row: users in no group on that (UTC) day. For the true org total, run the same query without `group_by[]`.

    - `service_tier: BetaAnalyticsServiceTier or null`

      Service tier the usage was served at. Populated only when `service_tier` is in `group_by[]`; null for usage with no service tier (for example, code execution).

      - `"batch"`

      - `"flex"`

      - `"flex_discount"`

      - `"priority"`

      - `"priority_on_demand"`

      - `"standard"`

    - `session_id: string or null`

      Claude Managed Agents session that incurred the usage. Populated only when `session_id` is in `group_by[]`; null for usage outside a managed session.

    - `slack_channel_id: string or null`

      Slack channel the usage originated from. Populated only when `slack_channel_id` is in `group_by[]`; null for usage outside Slack, for some Claude Tag usage that has no channel recorded, and for usage recorded before channel attribution was enabled.

    - `speed: BetaAnalyticsSpeed or null`

      Inference speed mode of the usage or cost: `fast` or `standard`. Null unless `speed` is in `group_by[]`.

      - `"fast"`

      - `"standard"`

    - `tags: map[map[string]] or null`

      The row's value for each tag in `group_by[]`, under its namespace, as in `{"claude_project": {"cost_code": "CC4410"}}`. A value is null for usage with no value for that key. Keys match ignoring case, so a row's key can differ in case from the key you sent. Under `claude_apps`, a value that isn't one of the key's values shows as `anthropic:unknown:<id>`, where `<id>` is the value's ID, or as `anthropic:unknown` if it has no ID. You can filter on these labels. Null unless a tag is in `group_by[]`.

    - `token_type: BetaAnalyticsTokenType or null`

      Token type when `cost_type` is `tokens`; null otherwise.

      - `"cache_creation.ephemeral_1h_input_tokens"`

      - `"cache_creation.ephemeral_5m_input_tokens"`

      - `"cache_read_input_tokens"`

      - `"output_tokens"`

      - `"uncached_input_tokens"`

    - `user_profile_id: string or null`

      User profile the usage was attributed to, as a tagged `uprof_` ID. Populated only when `user_profile_id` is in `group_by[]`; null for usage that named no profile.

    - `workspace_id: string or null`

      Workspace the usage occurred in, as a tagged workspace ID, including a Claude Platform organization's default workspace. Populated only when `workspace_id` is in `group_by[]`; null for usage in a Claude Enterprise organization's default workspace, which is its only workspace.

  - `starting_at: string`

    Start of the period this row covers (inclusive), as an RFC 3339 UTC timestamp: the start of the row's time bucket when a time-bucket width is set, otherwise the requested `starting_at` rounded down to the hour.

    format: date-time

- `data_refreshed_at: string or null`

  RFC 3339 timestamp of the export this response was served from. Null when no export yet covers any part of the requested range, in which case `data` is empty. Data beyond this watermark is incomplete; for stable results, set `ending_at` to this value or earlier. Data is typically refreshed every 4 hours. Values can be revised as late events arrive and reconciliation runs, until about 7 days after the end of the calendar month the usage falls in; for example, values for October 1 can change until about November 7.

  format: date-time

- `has_more: boolean`

  Whether another page is available. When true, pass `next_page` as the `page` parameter to fetch it.

- `next_page: string or null`

  Opaque cursor for the next page, or null when `has_more` is false. Pass it as the `page` parameter, keeping the other parameters unchanged. A cursor can expire after the underlying data refreshes; the request then returns HTTP 410 and pagination must restart from the first page.

#### Errors

Any method can also return the general [HTTP errors](https://platform.claude.com/docs/en/api/errors?sdk=http).

Each code below is the value of `error.details.error_code` in the response body.

- `cmek_key_disabled` (HTTP status 400)

  The workspace's customer-managed encryption key is disabled or revoked. Re-enable the key, then retry.

#### Example

```bash
curl -G https://api.anthropic.com/v1/organizations/analytics/cost \
    -H 'anthropic-version: 2026-10-21' \
    -H 'anthropic-beta: analytics-usage-cost-2026-08-24' \
    -H "Authorization: Bearer $ANTHROPIC_API_KEY" \
    -d 'starting_at=2026-09-01T00:00:00Z'
```

##### Response (200)

```json
{
  "data": [
    {
      "cost": {
        "amount": "41280.000000",
        "currency": "USD",
        "list_amount": "51600.000000",
        "requests": 128
      },
      "ending_at": "2026-10-01T00:00:00Z",
      "group": {
        "actor": {
          "deleted": false,
          "email_address": "user@example.com",
          "name": "Jane Doe",
          "type": "user_actor",
          "user_id": "user_01WxYzAbCdEfGhJkMnPqRsTu"
        },
        "actor_type": "user_actor",
        "agent_id": "agent_01VHd3EAGJ6PLkP9LM7DDu3f",
        "api_key_id": "apikey_01BcDeFgHjKmNpQrStUvWxYz",
        "claude_project_id": "claude_proj_01Nm7PqRsTuVwXyZaBcDeFgH",
        "claude_tag_category": "dm",
        "claude_tag_user_id": "U0123ABCDEF",
        "context_window": "0-200k",
        "cost_type": "tokens",
        "deployment_id": "depl_01JFC6ihzZHtAuyHsaENdJhY",
        "environment_id": "env_017oTjuGedHtjhJauVC5xGJD",
        "inference_geo": "global",
        "model": "claude-opus-5-5",
        "organization_id": "12345678-1234-5678-1234-567812345678",
        "product": "chat",
        "rbac_group_id": "rbac_group_012rppKaSVsmTo6NqRDXQXNF",
        "service_tier": "standard",
        "session_id": "sesn_0187kPDyNCwibNNvfaPEApCJ",
        "slack_channel_id": "C0123ABCDEF",
        "speed": "fast",
        "tags": {
          "foo": {
            "foo": "string"
          }
        },
        "token_type": "cache_creation.ephemeral_1h_input_tokens",
        "user_profile_id": "uprof_01M33NeYUQK2WV9PpYcsPHLi",
        "workspace_id": "wrkspc_01AbCdEfGhJkLmNpQrStUvWx"
      },
      "starting_at": "2026-09-01T00:00:00Z"
    }
  ],
  "data_refreshed_at": "2026-10-01T04:02:11Z",
  "has_more": true,
  "next_page": "next_page"
}
```

#### Example (Claude Platform on AWS)

```bash
curl -G https://aws-external-anthropic.$AWS_REGION.api.aws/v1/organizations/analytics/cost \
    -H 'anthropic-version: 2026-10-21' \
    -H 'anthropic-beta: analytics-usage-cost-2026-08-24' \
    --aws-sigv4 "aws:amz:$AWS_REGION:aws-external-anthropic" \
    --user "$AWS_ACCESS_KEY_ID:$AWS_SECRET_ACCESS_KEY" \
    -H "x-amz-security-token: $AWS_SESSION_TOKEN" \
    -H "anthropic-workspace-id: $ANTHROPIC_AWS_WORKSPACE_ID" \
    -d 'starting_at=2026-09-01T00:00:00Z'
```

#### Example (Google Cloud, Anthropic managed)

```bash
curl -G https://claude.googleapis.com/v1/projects/$ANTHROPIC_GOOGLE_CLOUD_PROJECT/locations/global/claudeOrganization/invoke/v1/organizations/analytics/cost \
    -H 'anthropic-version: 2026-10-21' \
    -H 'anthropic-beta: analytics-usage-cost-2026-08-24' \
    -H "Authorization: Bearer $(gcloud auth application-default print-access-token)" \
    -d 'starting_at=2026-09-01T00:00:00Z'
```

## Organization › Analytics › Usage Report

### Get Token Usage Over Time

**GET** `/v1/organizations/analytics/usage_report`

[Legacy] Get token usage over time across a date range.

Returns token usage bucketed by minute, hour, or day, optionally broken down by one or more `group_by[]` dimensions, such as product or model. Available to organizations on a Claude Enterprise plan. Requires an API key with the `read:analytics` scope.

This endpoint is one of the legacy Claude Enterprise usage and cost reports. For new integrations, use [`GET /v1/organizations/analytics/usage`](https://platform.claude.com/docs/en/api/beta/organization/analytics/usage/list?sdk=http) in the Usage and Cost Analytics API instead. To move an existing integration, see [Migrate from the Claude Enterprise usage and cost reports](https://platform.claude.com/docs/en/manage-claude/usage-cost-analytics-api?sdk=http#migrate-from-enterprise-analytics-reports).

#### Query parameters

- `starting_at: string`

  Start of range, inclusive. RFC 3339 tz-aware. Must be no earlier than 2026-01-01T00:00:00Z and, on the first page, on a UTC day no more than 456 days before the current UTC day.

  format: date-time

- `bucket_width: optional "1d" or "1h" or "1m"`

  Time bucket granularity.

  default: 1d

  - `"1d"`

  - `"1h"`

  - `"1m"`

- `"claude_tag_categories[]": optional array of BetaAnalyticsClaudeTagCategory`

  Filter to Claude Tag (Claude in Slack) usage in specific spend categories. Usage with no category never matches. Use `group_by[]=claude_tag_category` to break out per-category values.

  maxItems: 100

  - `"dm"`

  - `"engaged"`

  - `"monitoring"`

  - `"proactive"`

  - `"scheduled"`

- `"claude_tag_user_ids[]": optional array of string`

  Filter to Claude Tag (Claude in Slack) usage attributed to specific Slack users, by Slack user ID (for example `U0123ABCDEF`), not claude.ai user ID. Usage that is not Claude Tag, and Claude Tag usage not attributed to a single user, never matches. Use `group_by[]=claude_tag_user_id` to break out per-user values.

  maxItems: 100

- `"context_windows[]": optional array of BetaAnalyticsContextWindow`

  Filter to specific context-window pricing tiers. Use `group_by[]=context_window` to break out per-tier values.

  maxItems: 100

  - `"0-200k"`

  - `"200k-1M"`

- `ending_at: optional string`

  End of range, exclusive. When omitted, defaults to the earlier of now and `starting_at` + 31 days. The range may span at most 31 days. A `starting_at` or `ending_at` in the last second of a minute, such as 23:59:59, counts as the start of the next minute.

  format: date-time

- `"group_by[]": optional array of "claude_tag_category" or "claude_tag_user_id" or "context_window" or 6 more`

  Dimensions to break each time bucket out by. Defaults to no grouping (one total per bucket). Each bucket reports at most its top 100 groups; a group beyond that cap has no row in that bucket (there is no remainder row), so grouped buckets are not exhaustive when a dimension has more than 100 distinct values.

  maxItems: 100

  - `"claude_tag_category"`

  - `"claude_tag_user_id"`

  - `"context_window"`

  - `"inference_geo"`

  - `"model"`

  - `"product"`

  - `"rbac_group_id"`

  - `"slack_channel_id"`

  - `"speed"`

- `"inference_geos[]": optional array of BetaAnalyticsInferenceGeoFilter`

  Filter to specific inference regions. `not_available` matches rows where the region is unset. Use `group_by[]=inference_geo` to break out per-region values.

  maxItems: 100

  - `"global"`

  - `"not_available"`

  - `"us"`

- `limit: optional number`

  Maximum number of time buckets per page. Defaults and caps vary by `bucket_width` (`1d`: default 7, max 31; `1h`: default 24, max 168; `1m`: default 60, max 256).

  minimum: 1

- `"models[]": optional array of string`

  Models to include. Defaults to all models. Use `group_by[]=model` to break out per-model values.

  maxItems: 100

- `page: optional string`

  Opaque cursor from a previous response's `next_page` field.

- `"products[]": optional array of BetaAnalyticsProductFilter`

  Product surfaces to include. Defaults to all products. Use `group_by[]=product` to break out per-product values.

  maxItems: 100

  - `"chat"`

  - `"chat_cowork_unified"`

  - `"claude-tag"`

  - `"claude_code"`

  - `"claude_design"`

  - `"claude_in_chrome"`

  - `"claude_meetings"`

  - `"cowork"`

  - `"office_agent"`

  - `"science"`

- `"rbac_group_ids[]": optional array of string`

  Filter to usage attributed to specific RBAC groups. Accepts tagged RBAC group IDs (`rbac_group_...`) or bare group UUIDs. A row matches when the user belonged to any of the listed groups on the (UTC) day the usage occurred; usage with no group attribution never matches.

  maxItems: 100

- `"slack_channel_ids[]": optional array of string`

  Filter to usage originating from specific Slack channels. Use `group_by[]=slack_channel_id` to break out per-channel values.

  maxItems: 100

- `"speeds[]": optional array of "fast" or "standard"`

  Filter to fast or standard inference mode. Use `group_by[]=speed` to break out per-mode values.

  maxItems: 100

  - `"fast"`

  - `"standard"`

- `"user_ids[]": optional array of string`

  Filter to specific users by tagged user ID.

  maxItems: 100

#### Headers

- `"anthropic-version": optional string`

  The version of the Claude API you want to use.

  Read more about versioning and our version history [here](https://platform.claude.com/docs/en/api/versioning?sdk=http).

#### Returns

- `data: array of BetaAnalyticsUsageReportTimeBucket`

  Time buckets for this page, oldest first: one per `bucket_width` interval, including intervals with no data (their `results` list is empty). A page holds at most `limit` buckets.

  - `ending_at: string`

    End of the time bucket (exclusive) in RFC 3339 format.

    format: date-time

  - `results: array of BetaAnalyticsUsageBucketedResult`

    Rows for this time bucket. Empty when the bucket has no data; otherwise a single combined row when `group_by[]` is omitted, or one row per group (subject to the per-bucket group cap described on the `group_by[]` parameter).

    - `cache_creation: BetaCacheCreation`

      The number of input tokens for cache creation.

      - `ephemeral_1h_input_tokens: number`

        The number of input tokens used to create the 1 hour cache entry.

        default: 0, minimum: 0

      - `ephemeral_5m_input_tokens: number`

        The number of input tokens used to create the 5 minute cache entry.

        default: 0, minimum: 0

    - `cache_read_input_tokens: number`

      The number of input tokens read from the cache.

    - `claude_tag_category: BetaAnalyticsClaudeTagCategory or null`

      Claude Tag (Claude in Slack) spend category: `engaged` (a person addressed Claude in a channel or thread), `proactive` (Claude responded without being addressed), `scheduled` (a scheduled routine ran), `monitoring` (Claude watching a channel it was asked to monitor), or `dm` (direct messages with Claude). Populated only when `claude_tag_category` is in `group_by[]`; null for usage that is not Claude Tag. New categories may be added over time.

      - `"dm"`

      - `"engaged"`

      - `"monitoring"`

      - `"proactive"`

      - `"scheduled"`

    - `claude_tag_user_id: string or null`

      Slack user ID (for example `U0123ABCDEF`) of the member the Claude Tag (Claude in Slack) usage is attributed to, not a claude.ai user ID. Populated only when `claude_tag_user_id` is in `group_by[]`; null for usage that is not Claude Tag and for Claude Tag usage that is not attributed to a single user (for example `monitoring`, and `proactive` usage Claude initiated), so per-user rows can sum to less than the Claude Tag total. Cannot be combined with `group_by[]=rbac_group_id` or the `rbac_group_ids[]` filter.

    - `context_window: BetaAnalyticsContextWindow or null`

      Context-window pricing tier of the usage or cost. Null unless `context_window` is in `group_by[]`; it can also be null on grouped rows with no context-window tier, such as code execution.

      - `"0-200k"`

      - `"200k-1M"`

    - `inference_geo: "global" or "us" or null`

      Inference region of the usage or cost. Null unless `inference_geo` is in `group_by[]`; it can also be null on grouped rows where the region is not set (the rows that `inference_geos[]=not_available` matches).

      - `"global"`

      - `"us"`

    - `model: string or null`

      Model that produced the usage or cost, as a model name in the form the `models[]` filter accepts (for example, `claude-opus-5-5`). Null unless `model` is in `group_by[]`; it can also be null on grouped rows whose usage or cost is not attributed to a specific model, such as code execution or some flat fees.

    - `output_tokens: number`

      The number of output tokens generated.

    - `product: string or null`

      Product surface that produced the usage or cost. Null unless product is in `group_by[]`; it can also be null on grouped rows whose usage cannot be attributed to a known surface. Values include `chat`, `claude_code`, `cowork`, `office_agent`, `claude_in_chrome`, `claude_design`, `claude-tag`, `chat_cowork_unified`, `claude_meetings`, and `science`. `claude-tag` is Claude Tag, the Claude product in Slack. `chat_cowork_unified` is Chat and Cowork unified, Cowork's features inside claude.ai chat: chat and Cowork usage by a member who has it turned on is reported under this value instead of `chat` or `cowork`. It is accepted as a filter only where Chat and Cowork unified is available. `claude_meetings` is work that Claude Meetings runs for the organization rather than for a user account. Some of that work is reported under `claude_code` instead, including work from before the organization's reports began to show `claude_meetings`. Other Claude Meetings usage, such as Claude using a member's connectors in a meeting, is reported as a member's own usage and not under `claude_meetings`. `science` is Claude Science. Use of the Claude Science plugin in chat and Cowork can be reported under `chat`, `cowork`, or `chat_cowork_unified` instead. `cc_security_autopatch` is work that Claude Security runs for the organization. Some unattributed usage is reported as "other".

    - `rbac_group_id: string or null`

      RBAC group (team) the usage is attributed to, in the public tagged `rbac_group_...` spelling — the same spelling the activity resources use for this key, so the same team has one id across resources and it round-trips as an `rbac_group_ids[]` filter value. Populated only when `rbac_group_id` is in `group_by[]`. Any-membership semantics: a user in several groups contributes their full usage to each of those groups' rows, so the named-group rows overlap and their sum can exceed the org total. A null value is the single unassigned row: users in no group on that (UTC) day. For the true org total, run the same query without `group_by[]`.

    - `requests: number or null`

      Number of API requests in this row's scope. For sandbox / code-execution events, this counts execution spans rather than HTTP requests (these rows surface with `product: null`).

    - `server_tool_use: BetaAnalyticsServerToolUse`

      Server-side tool usage metrics.

      - `web_search_requests: number`

        The number of web search requests made.

    - `slack_channel_id: string or null`

      Slack channel the usage originated from. Populated only when `slack_channel_id` is in `group_by[]`; null for usage outside Slack, for some Claude Tag usage that has no channel recorded, and for usage recorded before channel attribution was enabled.

    - `speed: "fast" or "standard" or null`

      Inference speed mode of the usage or cost: `fast` or `standard`. Null unless `speed` is in `group_by[]`.

      - `"fast"`

      - `"standard"`

    - `uncached_input_tokens: number`

      The number of uncached input tokens processed.

  - `starting_at: string`

    Start of the time bucket (inclusive) in RFC 3339 format.

    format: date-time

- `data_refreshed_at: string or null`

  RFC 3339 timestamp of the newest data refresh this request reads, determined when the first page is served. Later pages return the same value unless the first page returned null. Null when no export yet covers any part of the requested range, in which case every bucket's `results` list is empty. Buckets beyond this watermark are incomplete; for stable results, set `ending_at` to this value or earlier. Data is typically refreshed every 4 hours. Values can be revised as late events arrive and reconciliation runs, until about 7 days after the end of the calendar month the usage falls in; for example, values for October 1 can change until about November 7.

  format: date-time

- `has_more: boolean`

  Whether another page is available. When true, pass `next_page` as the `page` parameter to fetch it.

- `next_page: string or null`

  Opaque cursor for the next page, or null when `has_more` is false. Pass it as the `page` parameter, keeping the other parameters unchanged. A cursor can expire after the underlying data refreshes; the request then returns HTTP 410 and pagination must restart from the first page.

- `organization_id: string`

  ID of the Organization.

#### Example

```bash
curl -G https://api.anthropic.com/v1/organizations/analytics/usage_report \
    -H 'anthropic-version: 2026-10-21' \
    -H "Authorization: Bearer $ANTHROPIC_API_KEY" \
    -d 'starting_at=2026-09-01T00:00:00Z'
```

##### Response (200)

```json
{
  "data": [
    {
      "ending_at": "2019-12-27T18:11:19.117Z",
      "results": [
        {
          "cache_creation": {
            "ephemeral_1h_input_tokens": 0,
            "ephemeral_5m_input_tokens": 0
          },
          "cache_read_input_tokens": 0,
          "claude_tag_category": "dm",
          "claude_tag_user_id": "U0123ABCDEF",
          "context_window": "0-200k",
          "inference_geo": "global",
          "model": "claude-opus-5-5",
          "output_tokens": 0,
          "product": "chat",
          "rbac_group_id": "rbac_group_012rppKaSVsmTo6NqRDXQXNF",
          "requests": 0,
          "server_tool_use": {
            "web_search_requests": 10
          },
          "slack_channel_id": "C0123ABCDEF",
          "speed": "fast",
          "uncached_input_tokens": 0
        }
      ],
      "starting_at": "2019-12-27T18:11:19.117Z"
    }
  ],
  "data_refreshed_at": "2019-12-27T18:11:19.117Z",
  "has_more": true,
  "next_page": "next_page",
  "organization_id": "org_013FP9SaFPBg7Kw7fetjn6cF"
}
```

## Organization › Analytics › User Usage Report

### Get Per-User Token Usage

**GET** `/v1/organizations/analytics/user_usage_report`

[Legacy] Get per-user token usage across a date range.

Returns usage per user, ranked by the chosen token metric; `group_by[]` or `bucket_width` splits a user across several rows. Use this to see which users consume the most tokens. Only usage attributed to a user account is included, so usage with no user account, such as Code Review usage and Claude Tag usage in Slack channels, is left out. Claude Tag one-to-one direct messages are included, with product `claude-tag`, only for members who have connected a Claude account. To see all usage by product, call `GET /v1/organizations/analytics/usage_report` with `group_by[]=product`. Available to organizations on a Claude Enterprise plan. Requires an API key with the `read:analytics` scope.

This endpoint is one of the legacy Claude Enterprise usage and cost reports. For new integrations, use [`GET /v1/organizations/analytics/usage`](https://platform.claude.com/docs/en/api/beta/organization/analytics/usage/list?sdk=http) in the Usage and Cost Analytics API instead. To move an existing integration, see [Migrate from the Claude Enterprise usage and cost reports](https://platform.claude.com/docs/en/manage-claude/usage-cost-analytics-api?sdk=http#migrate-from-enterprise-analytics-reports).

#### Query parameters

- `starting_at: string`

  Start of range, inclusive. RFC 3339 tz-aware. Must be no earlier than 2026-01-01T00:00:00Z and, on the first page, on a UTC day no more than 456 days before the current UTC day.

  format: date-time

- `bucket_width: optional "1d" or "1h" or "1m"`

  Time-bucket granularity. When set, each row's `starting_at` and `ending_at` are populated and one actor may span several rows (one per time bucket with usage). The time bucket counts toward `limit`, so one page can return multiple rows for the same actor. `ending_at` is required when `bucket_width` is set, and with `bucket_width="1m"` the range may span at most 24 hours. When omitted, each row aggregates the requested range with `starting_at` and `ending_at` each rounded down to the hour.

  - `"1d"`

  - `"1h"`

  - `"1m"`

- `"claude_tag_categories[]": optional array of BetaAnalyticsClaudeTagCategory`

  Filter to Claude Tag (Claude in Slack) usage in specific spend categories. Usage with no category never matches. Use `group_by[]=claude_tag_category` to break out per-category values.

  maxItems: 100

  - `"dm"`

  - `"engaged"`

  - `"monitoring"`

  - `"proactive"`

  - `"scheduled"`

- `"claude_tag_user_ids[]": optional array of string`

  Filter to Claude Tag (Claude in Slack) usage attributed to specific Slack users, by Slack user ID (for example `U0123ABCDEF`), not claude.ai user ID. Usage that is not Claude Tag, and Claude Tag usage not attributed to a single user, never matches. Use `group_by[]=claude_tag_user_id` to break out per-user values.

  maxItems: 100

- `"context_windows[]": optional array of BetaAnalyticsContextWindow`

  Filter to specific context-window pricing tiers. Use `group_by[]=context_window` to break out per-tier values.

  maxItems: 100

  - `"0-200k"`

  - `"200k-1M"`

- `ending_at: optional string`

  End of range, exclusive. When omitted, defaults to the earlier of now and `starting_at` + 31 days. The range may span at most 31 days. A `starting_at` or `ending_at` in the last second of a minute, such as 23:59:59, counts as the start of the next minute.

  format: date-time

- `exclude_deleted_users: optional boolean`

  If true, omit rows for users who are deleted (`deleted: true`). A page may contain fewer than `limit` rows; use `has_more` and `next_page` to paginate as usual.

  default: false

- `"group_by[]": optional array of "claude_tag_category" or "claude_tag_user_id" or "context_window" or 6 more`

  Break each actor's row out by the given dimensions. Accepts the same values as the bucketed `/usage_report` endpoint. `limit` bounds (actor × time bucket × dimension) rows — with dimensions or `bucket_width` present, one actor may span several rows.

  maxItems: 100

  - `"claude_tag_category"`

  - `"claude_tag_user_id"`

  - `"context_window"`

  - `"inference_geo"`

  - `"model"`

  - `"product"`

  - `"rbac_group_id"`

  - `"slack_channel_id"`

  - `"speed"`

- `"inference_geos[]": optional array of BetaAnalyticsInferenceGeoFilter`

  Filter to specific inference regions. `not_available` matches rows where the region is unset. Use `group_by[]=inference_geo` to break out per-region values.

  maxItems: 100

  - `"global"`

  - `"not_available"`

  - `"us"`

- `limit: optional number`

  Number of rows per page (1-1000, default 20). One row per actor unless `group_by[]` or `bucket_width` splits an actor across rows; `cost_type`/`token_type` fan-out rows (cost endpoint only) are the exception — they do not count toward this limit, so `data` can exceed it.

  default: 20, minimum: 1, maximum: 1000

- `"models[]": optional array of string`

  Models to include. Defaults to all models. Use `group_by[]=model` to break out per-model values.

  maxItems: 100

- `order: optional "asc" or "desc"`

  Sort direction. Defaults to `desc`.

  default: desc

  - `"asc"`

  - `"desc"`

- `order_by: optional "output_tokens" or "requests" or "total_tokens" or "uncached_input_tokens"`

  Metric to rank actors by. Defaults to `total_tokens`.

  default: total_tokens

  - `"output_tokens"`

  - `"requests"`

  - `"total_tokens"`

  - `"uncached_input_tokens"`

- `page: optional string`

  Opaque cursor from a previous response's `next_page` field.

- `"products[]": optional array of BetaAnalyticsProductFilter`

  Product surfaces to include. Defaults to all products.

  maxItems: 100

  - `"chat"`

  - `"chat_cowork_unified"`

  - `"claude-tag"`

  - `"claude_code"`

  - `"claude_design"`

  - `"claude_in_chrome"`

  - `"claude_meetings"`

  - `"cowork"`

  - `"office_agent"`

  - `"science"`

- `"rbac_group_ids[]": optional array of string`

  Filter to usage attributed to specific RBAC groups. Accepts tagged RBAC group IDs (`rbac_group_...`) or bare group UUIDs. A row matches when the user belonged to any of the listed groups on the (UTC) day the usage occurred; usage with no group attribution never matches.

  maxItems: 100

- `"slack_channel_ids[]": optional array of string`

  Filter to usage originating from specific Slack channels. Use `group_by[]=slack_channel_id` to break out per-channel values.

  maxItems: 100

- `"speeds[]": optional array of "fast" or "standard"`

  Filter to fast or standard inference mode. Use `group_by[]=speed` to break out per-mode values.

  maxItems: 100

  - `"fast"`

  - `"standard"`

- `"user_ids[]": optional array of string`

  Filter to specific users by tagged user ID.

  maxItems: 100

#### Headers

- `"anthropic-version": optional string`

  The version of the Claude API you want to use.

  Read more about versioning and our version history [here](https://platform.claude.com/docs/en/api/versioning?sdk=http).

#### Returns

- `data: array of BetaAnalyticsUsageUsersItem`

  Rows for this page, ranked by `order_by` in the `order` direction. One row per user, or several per user when `group_by[]` or `bucket_width` breaks that user's usage or cost out across rows. Rows split out by `cost_type` or `token_type` (cost endpoint only) stay adjacent and are ranked as one unit.

  - `actor: BetaAnalyticsUserActor`

    The user this row's usage or cost is attributed to. Always a `user_actor`.

    - `BetaAnalyticsUserActor object`

      - `type: "user_actor"`

        Actor type. Always `"user_actor"`.

      - `deleted: boolean`

        True when the account has been deleted, or when the user is no longer a member of the organization or its associated organizations (for example, their membership was removed or they were deprovisioned via your identity provider). `email_address` and `name` follow the rules described on those fields. The `user_id` is still populated for reconciliation.

      - `email_address: string or null`

        The user's email address, including for most users who are no longer members of the organization or its associated organizations. Null when the account has been deleted and for system-minted service accounts, which have no person's mailbox behind them (check `name`). Can also be withheld (null) for a user who is no longer a member.

      - `name: string or null`

        The user's full name. Null when the user has not set a name. Returns `"Deleted User"` when the account itself has been deleted, or when the user is no longer a member of the organization or its associated organizations and the organization has chosen to hide the names of removed users. Otherwise, the name stays populated for removed users, unless `email_address` is withheld. The name is then null too. Rows for system-minted service accounts render the service name (for example, `"Claude Security"`) or null.

      - `user_id: string`

        Tagged user ID.

  - `cache_creation: BetaCacheCreation`

    The number of input tokens for cache creation.

    - `ephemeral_1h_input_tokens: number`

      The number of input tokens used to create the 1 hour cache entry.

      default: 0, minimum: 0

    - `ephemeral_5m_input_tokens: number`

      The number of input tokens used to create the 5 minute cache entry.

      default: 0, minimum: 0

  - `cache_read_input_tokens: number`

    The number of input tokens read from the cache.

  - `claude_tag_category: BetaAnalyticsClaudeTagCategory or null`

    Claude Tag (Claude in Slack) spend category: `engaged` (a person addressed Claude in a channel or thread), `proactive` (Claude responded without being addressed), `scheduled` (a scheduled routine ran), `monitoring` (Claude watching a channel it was asked to monitor), or `dm` (direct messages with Claude). Populated only when `claude_tag_category` is in `group_by[]`; null for usage that is not Claude Tag. New categories may be added over time.

    - `"dm"`

    - `"engaged"`

    - `"monitoring"`

    - `"proactive"`

    - `"scheduled"`

  - `claude_tag_user_id: string or null`

    Slack user ID (for example `U0123ABCDEF`) of the member the Claude Tag (Claude in Slack) usage is attributed to, not a claude.ai user ID. Populated only when `claude_tag_user_id` is in `group_by[]`; null for usage that is not Claude Tag and for Claude Tag usage that is not attributed to a single user (for example `monitoring`, and `proactive` usage Claude initiated), so per-user rows can sum to less than the Claude Tag total. Cannot be combined with `group_by[]=rbac_group_id` or the `rbac_group_ids[]` filter.

  - `context_window: BetaAnalyticsContextWindow or null`

    Context-window pricing tier of the usage or cost. Null unless `context_window` is in `group_by[]`; it can also be null on grouped rows with no context-window tier, such as code execution.

    - `"0-200k"`

    - `"200k-1M"`

  - `ending_at: string or null`

    End of the row's UTC time bucket (exclusive), as an RFC 3339 timestamp; equal to `starting_at` plus one `bucket_width`. Null unless `bucket_width` is set.

    format: date-time

  - `inference_geo: "global" or "us" or null`

    Inference region of the usage or cost. Null unless `inference_geo` is in `group_by[]`; it can also be null on grouped rows where the region is not set (the rows that `inference_geos[]=not_available` matches).

    - `"global"`

    - `"us"`

  - `model: string or null`

    Model that produced the usage or cost, as a model name in the form the `models[]` filter accepts (for example, `claude-opus-5-5`). Null unless `model` is in `group_by[]`; it can also be null on grouped rows whose usage or cost is not attributed to a specific model, such as code execution or some flat fees.

  - `output_tokens: number`

    The number of output tokens generated.

  - `product: string or null`

    Product surface that produced the usage or cost. Null unless product is in `group_by[]`; it can also be null on grouped rows whose usage cannot be attributed to a known surface. Values include `chat`, `claude_code`, `cowork`, `office_agent`, `claude_in_chrome`, `claude_design`, `claude-tag`, `chat_cowork_unified`, `claude_meetings`, and `science`. `claude-tag` is Claude Tag, the Claude product in Slack. `chat_cowork_unified` is Chat and Cowork unified, Cowork's features inside claude.ai chat: chat and Cowork usage by a member who has it turned on is reported under this value instead of `chat` or `cowork`. It is accepted as a filter only where Chat and Cowork unified is available. `claude_meetings` is work that Claude Meetings runs for the organization rather than for a user account. Some of that work is reported under `claude_code` instead, including work from before the organization's reports began to show `claude_meetings`. Other Claude Meetings usage, such as Claude using a member's connectors in a meeting, is reported as a member's own usage and not under `claude_meetings`. `science` is Claude Science. Use of the Claude Science plugin in chat and Cowork can be reported under `chat`, `cowork`, or `chat_cowork_unified` instead. `cc_security_autopatch` is work that Claude Security runs for the organization. Some unattributed usage is reported as "other".

  - `rbac_group_id: string or null`

    RBAC group (team) the usage is attributed to, in the public tagged `rbac_group_...` spelling — the same spelling the activity resources use for this key, so the same team has one id across resources and it round-trips as an `rbac_group_ids[]` filter value. Populated only when `rbac_group_id` is in `group_by[]`. Any-membership semantics: a user in several groups contributes their full usage to each of those groups' rows, so the named-group rows overlap and their sum can exceed the org total. A null value is the single unassigned row: users in no group on that (UTC) day. For the true org total, run the same query without `group_by[]`.

  - `requests: number or null`

    Number of API requests in this row's scope. For sandbox / code-execution events, this counts execution spans rather than HTTP requests (these rows surface with `product: null`).

  - `server_tool_use: BetaAnalyticsServerToolUse`

    Server-side tool usage metrics.

    - `web_search_requests: number`

      The number of web search requests made.

  - `slack_channel_id: string or null`

    Slack channel the usage originated from. Populated only when `slack_channel_id` is in `group_by[]`; null for usage outside Slack, for some Claude Tag usage that has no channel recorded, and for usage recorded before channel attribution was enabled.

  - `speed: "fast" or "standard" or null`

    Inference speed mode of the usage or cost: `fast` or `standard`. Null unless `speed` is in `group_by[]`.

    - `"fast"`

    - `"standard"`

  - `starting_at: string or null`

    Start of the row's UTC time bucket (inclusive), as an RFC 3339 timestamp. Null unless `bucket_width` is set; without `bucket_width`, each row aggregates the requested range with `starting_at` and `ending_at` each rounded down to the hour.

    format: date-time

  - `total_tokens: number`

    Total token count across all token types. This is the value the default `order_by` (`total_tokens`) sorts on.

  - `uncached_input_tokens: number`

    The number of uncached input tokens processed.

- `data_refreshed_at: string or null`

  RFC 3339 timestamp of the export this response was served from. Null when no export yet covers any part of the requested range, in which case `data` is empty. Data beyond this watermark is incomplete; for stable results, set `ending_at` to this value or earlier. Data is typically refreshed every 4 hours. Values can be revised as late events arrive and reconciliation runs, until about 7 days after the end of the calendar month the usage falls in; for example, values for October 1 can change until about November 7.

  format: date-time

- `has_more: boolean`

  Whether another page is available. When true, pass `next_page` as the `page` parameter to fetch it.

- `next_page: string or null`

  Opaque cursor for the next page, or null when `has_more` is false. Pass it as the `page` parameter, keeping the other parameters unchanged. A cursor can expire after the underlying data refreshes; the request then returns HTTP 410 and pagination must restart from the first page.

- `organization_id: string`

  ID of the Organization.

#### Example

```bash
curl -G https://api.anthropic.com/v1/organizations/analytics/user_usage_report \
    -H 'anthropic-version: 2026-10-21' \
    -H "Authorization: Bearer $ANTHROPIC_API_KEY" \
    -d 'starting_at=2026-09-01T00:00:00Z'
```

##### Response (200)

```json
{
  "data": [
    {
      "actor": {
        "deleted": true,
        "email_address": "jane@example.com",
        "name": "Jane Smith",
        "type": "user_actor",
        "user_id": "user_01AbCdEfGhIjKlMnOpQrSt"
      },
      "cache_creation": {
        "ephemeral_1h_input_tokens": 0,
        "ephemeral_5m_input_tokens": 0
      },
      "cache_read_input_tokens": 3200000,
      "claude_tag_category": "dm",
      "claude_tag_user_id": "U0123ABCDEF",
      "context_window": "0-200k",
      "ending_at": "2019-12-27T18:11:19.117Z",
      "inference_geo": "global",
      "model": "claude-opus-5-5",
      "output_tokens": 891000,
      "product": "chat",
      "rbac_group_id": "rbac_group_012rppKaSVsmTo6NqRDXQXNF",
      "requests": 128,
      "server_tool_use": {
        "web_search_requests": 10
      },
      "slack_channel_id": "C0123ABCDEF",
      "speed": "fast",
      "starting_at": "2019-12-27T18:11:19.117Z",
      "total_tokens": 5377000,
      "uncached_input_tokens": 1284500
    }
  ],
  "data_refreshed_at": "2019-12-27T18:11:19.117Z",
  "has_more": true,
  "next_page": "next_page",
  "organization_id": "org_013FP9SaFPBg7Kw7fetjn6cF"
}
```

## Organization › Analytics › Cost Report

### Get Cost Over Time

**GET** `/v1/organizations/analytics/cost_report`

[Legacy] Get cost in USD over time across a date range.

Returns cost bucketed by minute, hour, or day, optionally broken down by one or more `group_by[]` dimensions, such as model or cost type. Available to organizations on a Claude Enterprise plan. Requires an API key with the `read:analytics` scope.

This endpoint is one of the legacy Claude Enterprise usage and cost reports. For new integrations, use [`GET /v1/organizations/analytics/cost`](https://platform.claude.com/docs/en/api/beta/organization/analytics/cost/list?sdk=http) in the Usage and Cost Analytics API instead. To move an existing integration, see [Migrate from the Claude Enterprise usage and cost reports](https://platform.claude.com/docs/en/manage-claude/usage-cost-analytics-api?sdk=http#migrate-from-enterprise-analytics-reports).

#### Query parameters

- `starting_at: string`

  Start of range, inclusive. RFC 3339 tz-aware. Must be no earlier than 2026-01-01T00:00:00Z and, on the first page, on a UTC day no more than 456 days before the current UTC day.

  format: date-time

- `bucket_width: optional "1d" or "1h" or "1m"`

  Time bucket granularity.

  default: 1d

  - `"1d"`

  - `"1h"`

  - `"1m"`

- `"claude_tag_categories[]": optional array of BetaAnalyticsClaudeTagCategory`

  Filter to Claude Tag (Claude in Slack) usage in specific spend categories. Usage with no category never matches. Use `group_by[]=claude_tag_category` to break out per-category values.

  maxItems: 100

  - `"dm"`

  - `"engaged"`

  - `"monitoring"`

  - `"proactive"`

  - `"scheduled"`

- `"claude_tag_user_ids[]": optional array of string`

  Filter to Claude Tag (Claude in Slack) usage attributed to specific Slack users, by Slack user ID (for example `U0123ABCDEF`), not claude.ai user ID. Usage that is not Claude Tag, and Claude Tag usage not attributed to a single user, never matches. Use `group_by[]=claude_tag_user_id` to break out per-user values.

  maxItems: 100

- `"context_windows[]": optional array of BetaAnalyticsContextWindow`

  Filter to specific context-window pricing tiers. Use `group_by[]=context_window` to break out per-tier values.

  maxItems: 100

  - `"0-200k"`

  - `"200k-1M"`

- `ending_at: optional string`

  End of range, exclusive. When omitted, defaults to the earlier of now and `starting_at` + 31 days. The range may span at most 31 days. A `starting_at` or `ending_at` in the last second of a minute, such as 23:59:59, counts as the start of the next minute.

  format: date-time

- `"group_by[]": optional array of "claude_tag_category" or "claude_tag_user_id" or "context_window" or 8 more`

  Dimensions to break each time bucket out by. Defaults to no grouping (one total per bucket). Each bucket reports at most its top 100 groups; a group beyond that cap has no row in that bucket (there is no remainder row), so grouped buckets are not exhaustive when a dimension has more than 100 distinct values.

  maxItems: 100

  - `"claude_tag_category"`

  - `"claude_tag_user_id"`

  - `"context_window"`

  - `"cost_type"`

  - `"inference_geo"`

  - `"model"`

  - `"product"`

  - `"rbac_group_id"`

  - `"slack_channel_id"`

  - `"speed"`

  - `"token_type"`

- `"inference_geos[]": optional array of BetaAnalyticsInferenceGeoFilter`

  Filter to specific inference regions. `not_available` matches rows where the region is unset. Use `group_by[]=inference_geo` to break out per-region values.

  maxItems: 100

  - `"global"`

  - `"not_available"`

  - `"us"`

- `limit: optional number`

  Maximum number of time buckets per page. Defaults and caps vary by `bucket_width` (`1d`: default 7, max 31; `1h`: default 24, max 168; `1m`: default 60, max 256).

  minimum: 1

- `"models[]": optional array of string`

  Models to include. Defaults to all models. Use `group_by[]=model` to break out per-model values.

  maxItems: 100

- `page: optional string`

  Opaque cursor from a previous response's `next_page` field.

- `"products[]": optional array of BetaAnalyticsProductFilter`

  Product surfaces to include. Defaults to all products. Use `group_by[]=product` to break out per-product values.

  maxItems: 100

  - `"chat"`

  - `"chat_cowork_unified"`

  - `"claude-tag"`

  - `"claude_code"`

  - `"claude_design"`

  - `"claude_in_chrome"`

  - `"claude_meetings"`

  - `"cowork"`

  - `"office_agent"`

  - `"science"`

- `"rbac_group_ids[]": optional array of string`

  Filter to usage attributed to specific RBAC groups. Accepts tagged RBAC group IDs (`rbac_group_...`) or bare group UUIDs. A row matches when the user belonged to any of the listed groups on the (UTC) day the usage occurred; usage with no group attribution never matches.

  maxItems: 100

- `"slack_channel_ids[]": optional array of string`

  Filter to usage originating from specific Slack channels. Use `group_by[]=slack_channel_id` to break out per-channel values.

  maxItems: 100

- `"speeds[]": optional array of "fast" or "standard"`

  Filter to fast or standard inference mode. Use `group_by[]=speed` to break out per-mode values.

  maxItems: 100

  - `"fast"`

  - `"standard"`

- `"user_ids[]": optional array of string`

  Filter to specific users by tagged user ID.

  maxItems: 100

#### Headers

- `"anthropic-version": optional string`

  The version of the Claude API you want to use.

  Read more about versioning and our version history [here](https://platform.claude.com/docs/en/api/versioning?sdk=http).

#### Returns

- `data: array of BetaAnalyticsCostReportTimeBucket`

  Time buckets for this page, oldest first: one per `bucket_width` interval, including intervals with no data (their `results` list is empty). A page holds at most `limit` buckets.

  - `ending_at: string`

    End of the time bucket (exclusive) in RFC 3339 format.

    format: date-time

  - `results: array of BetaAnalyticsCostBucketedResult`

    Rows for this time bucket. Empty when the bucket has no data; otherwise a single combined row when `group_by[]` is omitted, or one row per group (subject to the per-bucket group cap described on the `group_by[]` parameter).

    - `amount: string`

      Amount (post-discount, pre-credit) in fractional cents.

    - `claude_tag_category: BetaAnalyticsClaudeTagCategory or null`

      Claude Tag (Claude in Slack) spend category: `engaged` (a person addressed Claude in a channel or thread), `proactive` (Claude responded without being addressed), `scheduled` (a scheduled routine ran), `monitoring` (Claude watching a channel it was asked to monitor), or `dm` (direct messages with Claude). Populated only when `claude_tag_category` is in `group_by[]`; null for usage that is not Claude Tag. New categories may be added over time.

      - `"dm"`

      - `"engaged"`

      - `"monitoring"`

      - `"proactive"`

      - `"scheduled"`

    - `claude_tag_user_id: string or null`

      Slack user ID (for example `U0123ABCDEF`) of the member the Claude Tag (Claude in Slack) usage is attributed to, not a claude.ai user ID. Populated only when `claude_tag_user_id` is in `group_by[]`; null for usage that is not Claude Tag and for Claude Tag usage that is not attributed to a single user (for example `monitoring`, and `proactive` usage Claude initiated), so per-user rows can sum to less than the Claude Tag total. Cannot be combined with `group_by[]=rbac_group_id` or the `rbac_group_ids[]` filter.

    - `context_window: BetaAnalyticsContextWindow or null`

      Context-window pricing tier of the usage or cost. Null unless `context_window` is in `group_by[]`; it can also be null on grouped rows with no context-window tier, such as code execution.

      - `"0-200k"`

      - `"200k-1M"`

    - `cost_type: BetaAnalyticsCostType or null`

      Cost component when `group_by[]=cost_type`; null otherwise (amount is the combined total).

      - `"code_execution"`

      - `"tokens"`

      - `"web_search"`

    - `currency: string`

      Currency code for the cost amount. Currently always `"USD"`.

      default: USD

    - `inference_geo: "global" or "us" or null`

      Inference region of the usage or cost. Null unless `inference_geo` is in `group_by[]`; it can also be null on grouped rows where the region is not set (the rows that `inference_geos[]=not_available` matches).

      - `"global"`

      - `"us"`

    - `list_amount: string`

      List-price amount (pre-discount) in fractional cents.

    - `model: string or null`

      Model that produced the usage or cost, as a model name in the form the `models[]` filter accepts (for example, `claude-opus-5-5`). Null unless `model` is in `group_by[]`; it can also be null on grouped rows whose usage or cost is not attributed to a specific model, such as code execution or some flat fees.

    - `product: string or null`

      Product surface that produced the usage or cost. Null unless product is in `group_by[]`; it can also be null on grouped rows whose usage cannot be attributed to a known surface. Values include `chat`, `claude_code`, `cowork`, `office_agent`, `claude_in_chrome`, `claude_design`, `claude-tag`, `chat_cowork_unified`, `claude_meetings`, and `science`. `claude-tag` is Claude Tag, the Claude product in Slack. `chat_cowork_unified` is Chat and Cowork unified, Cowork's features inside claude.ai chat: chat and Cowork usage by a member who has it turned on is reported under this value instead of `chat` or `cowork`. It is accepted as a filter only where Chat and Cowork unified is available. `claude_meetings` is work that Claude Meetings runs for the organization rather than for a user account. Some of that work is reported under `claude_code` instead, including work from before the organization's reports began to show `claude_meetings`. Other Claude Meetings usage, such as Claude using a member's connectors in a meeting, is reported as a member's own usage and not under `claude_meetings`. `science` is Claude Science. Use of the Claude Science plugin in chat and Cowork can be reported under `chat`, `cowork`, or `chat_cowork_unified` instead. `cc_security_autopatch` is work that Claude Security runs for the organization. Some unattributed usage is reported as "other".

    - `rbac_group_id: string or null`

      RBAC group (team) the usage is attributed to, in the public tagged `rbac_group_...` spelling — the same spelling the activity resources use for this key, so the same team has one id across resources and it round-trips as an `rbac_group_ids[]` filter value. Populated only when `rbac_group_id` is in `group_by[]`. Any-membership semantics: a user in several groups contributes their full usage to each of those groups' rows, so the named-group rows overlap and their sum can exceed the org total. A null value is the single unassigned row: users in no group on that (UTC) day. For the true org total, run the same query without `group_by[]`.

    - `requests: number or null`

      Number of API requests in this row's scope. Null when `group_by` includes `cost_type` or `token_type` (the count has no per-component attribution; read it from the ungrouped response). For sandbox / code-execution events, this counts execution spans rather than HTTP requests (these rows surface with `product: null`).

    - `slack_channel_id: string or null`

      Slack channel the usage originated from. Populated only when `slack_channel_id` is in `group_by[]`; null for usage outside Slack, for some Claude Tag usage that has no channel recorded, and for usage recorded before channel attribution was enabled.

    - `speed: "fast" or "standard" or null`

      Inference speed mode of the usage or cost: `fast` or `standard`. Null unless `speed` is in `group_by[]`.

      - `"fast"`

      - `"standard"`

    - `token_type: BetaAnalyticsTokenType or null`

      Token type when `group_by[]=token_type` and `cost_type=tokens`; null otherwise.

      - `"cache_creation.ephemeral_1h_input_tokens"`

      - `"cache_creation.ephemeral_5m_input_tokens"`

      - `"cache_read_input_tokens"`

      - `"output_tokens"`

      - `"uncached_input_tokens"`

  - `starting_at: string`

    Start of the time bucket (inclusive) in RFC 3339 format.

    format: date-time

- `data_refreshed_at: string or null`

  RFC 3339 timestamp of the newest data refresh this request reads, determined when the first page is served. Later pages return the same value unless the first page returned null. Null when no export yet covers any part of the requested range, in which case every bucket's `results` list is empty. Buckets beyond this watermark are incomplete; for stable results, set `ending_at` to this value or earlier. Data is typically refreshed every 4 hours. Values can be revised as late events arrive and reconciliation runs, until about 7 days after the end of the calendar month the usage falls in; for example, values for October 1 can change until about November 7.

  format: date-time

- `has_more: boolean`

  Whether another page is available. When true, pass `next_page` as the `page` parameter to fetch it.

- `next_page: string or null`

  Opaque cursor for the next page, or null when `has_more` is false. Pass it as the `page` parameter, keeping the other parameters unchanged. A cursor can expire after the underlying data refreshes; the request then returns HTTP 410 and pagination must restart from the first page.

- `organization_id: string`

  ID of the Organization.

#### Example

```bash
curl -G https://api.anthropic.com/v1/organizations/analytics/cost_report \
    -H 'anthropic-version: 2026-10-21' \
    -H "Authorization: Bearer $ANTHROPIC_API_KEY" \
    -d 'starting_at=2026-09-01T00:00:00Z'
```

##### Response (200)

```json
{
  "data": [
    {
      "ending_at": "2019-12-27T18:11:19.117Z",
      "results": [
        {
          "amount": "amount",
          "claude_tag_category": "dm",
          "claude_tag_user_id": "U0123ABCDEF",
          "context_window": "0-200k",
          "cost_type": "code_execution",
          "currency": "USD",
          "inference_geo": "global",
          "list_amount": "list_amount",
          "model": "claude-opus-5-5",
          "product": "chat",
          "rbac_group_id": "rbac_group_012rppKaSVsmTo6NqRDXQXNF",
          "requests": 0,
          "slack_channel_id": "C0123ABCDEF",
          "speed": "fast",
          "token_type": "cache_creation.ephemeral_1h_input_tokens"
        }
      ],
      "starting_at": "2019-12-27T18:11:19.117Z"
    }
  ],
  "data_refreshed_at": "2019-12-27T18:11:19.117Z",
  "has_more": true,
  "next_page": "next_page",
  "organization_id": "org_013FP9SaFPBg7Kw7fetjn6cF"
}
```

## Organization › Analytics › User Cost Report

### Get Per-User Cost

**GET** `/v1/organizations/analytics/user_cost_report`

[Legacy] Get per-user cost in USD across a date range.

Returns cost per user, ranked by spend; `group_by[]` or `bucket_width` splits a user across several rows. Use this to see which users account for the most cost. Only cost attributed to a user account is included, so cost with no user account, such as Code Review usage and Claude Tag usage in Slack channels, is left out. Claude Tag one-to-one direct messages are included, with product `claude-tag`, only for members who have connected a Claude account. To see all cost by product, call `GET /v1/organizations/analytics/cost_report` with `group_by[]=product`. Available to organizations on a Claude Enterprise plan. Requires an API key with the `read:analytics` scope.

This endpoint is one of the legacy Claude Enterprise usage and cost reports. For new integrations, use [`GET /v1/organizations/analytics/cost`](https://platform.claude.com/docs/en/api/beta/organization/analytics/cost/list?sdk=http) in the Usage and Cost Analytics API instead. To move an existing integration, see [Migrate from the Claude Enterprise usage and cost reports](https://platform.claude.com/docs/en/manage-claude/usage-cost-analytics-api?sdk=http#migrate-from-enterprise-analytics-reports).

#### Query parameters

- `starting_at: string`

  Start of range, inclusive. RFC 3339 tz-aware. Must be no earlier than 2026-01-01T00:00:00Z and, on the first page, on a UTC day no more than 456 days before the current UTC day.

  format: date-time

- `bucket_width: optional "1d" or "1h" or "1m"`

  Time-bucket granularity. When set, each row's `starting_at` and `ending_at` are populated and one actor may span several rows (one per time bucket with usage). The time bucket counts toward `limit`, so one page can return multiple rows for the same actor. `ending_at` is required when `bucket_width` is set, and with `bucket_width="1m"` the range may span at most 24 hours. When omitted, each row aggregates the requested range with `starting_at` and `ending_at` each rounded down to the hour.

  - `"1d"`

  - `"1h"`

  - `"1m"`

- `"claude_tag_categories[]": optional array of BetaAnalyticsClaudeTagCategory`

  Filter to Claude Tag (Claude in Slack) usage in specific spend categories. Usage with no category never matches. Use `group_by[]=claude_tag_category` to break out per-category values.

  maxItems: 100

  - `"dm"`

  - `"engaged"`

  - `"monitoring"`

  - `"proactive"`

  - `"scheduled"`

- `"claude_tag_user_ids[]": optional array of string`

  Filter to Claude Tag (Claude in Slack) usage attributed to specific Slack users, by Slack user ID (for example `U0123ABCDEF`), not claude.ai user ID. Usage that is not Claude Tag, and Claude Tag usage not attributed to a single user, never matches. Use `group_by[]=claude_tag_user_id` to break out per-user values.

  maxItems: 100

- `"context_windows[]": optional array of BetaAnalyticsContextWindow`

  Filter to specific context-window pricing tiers. Use `group_by[]=context_window` to break out per-tier values.

  maxItems: 100

  - `"0-200k"`

  - `"200k-1M"`

- `ending_at: optional string`

  End of range, exclusive. When omitted, defaults to the earlier of now and `starting_at` + 31 days. The range may span at most 31 days. A `starting_at` or `ending_at` in the last second of a minute, such as 23:59:59, counts as the start of the next minute.

  format: date-time

- `exclude_deleted_users: optional boolean`

  If true, omit rows for users who are deleted (`deleted: true`). A page may contain fewer than `limit` rows; use `has_more` and `next_page` to paginate as usual.

  default: false

- `"group_by[]": optional array of "claude_tag_category" or "claude_tag_user_id" or "context_window" or 8 more`

  Break each actor's row out by the given dimensions. Accepts the same values as the bucketed `/cost_report` endpoint. The `product`, `model`, `context_window`, `inference_geo`, and `speed` dimensions — and the time bucket, when `bucket_width` is set — count toward `limit`. `cost_type` and `token_type` do not: `cost_type` returns one row per cost component (tokens, web search, code execution); `token_type` returns one row per token type, each with `cost_type: "tokens"`; combining both returns the per-token-type rows plus the web-search and code-execution rows. A page can therefore contain more rows than `limit` when `cost_type` or `token_type` is requested.

  maxItems: 100

  - `"claude_tag_category"`

  - `"claude_tag_user_id"`

  - `"context_window"`

  - `"cost_type"`

  - `"inference_geo"`

  - `"model"`

  - `"product"`

  - `"rbac_group_id"`

  - `"slack_channel_id"`

  - `"speed"`

  - `"token_type"`

- `"inference_geos[]": optional array of BetaAnalyticsInferenceGeoFilter`

  Filter to specific inference regions. `not_available` matches rows where the region is unset. Use `group_by[]=inference_geo` to break out per-region values.

  maxItems: 100

  - `"global"`

  - `"not_available"`

  - `"us"`

- `limit: optional number`

  Number of rows per page (1-1000, default 20). One row per actor unless `group_by[]` or `bucket_width` splits an actor across rows; `cost_type`/`token_type` fan-out rows (cost endpoint only) are the exception — they do not count toward this limit, so `data` can exceed it.

  default: 20, minimum: 1, maximum: 1000

- `"models[]": optional array of string`

  Models to include. Defaults to all models. Use `group_by[]=model` to break out per-model values.

  maxItems: 100

- `order: optional "asc" or "desc"`

  Sort direction. Defaults to `desc`.

  default: desc

  - `"asc"`

  - `"desc"`

- `order_by: optional "amount" or "list_amount"`

  Metric to rank actors by. Defaults to `amount`.

  default: amount

  - `"amount"`

  - `"list_amount"`

- `page: optional string`

  Opaque cursor from a previous response's `next_page` field.

- `"products[]": optional array of BetaAnalyticsProductFilter`

  Product surfaces to include. Defaults to all products.

  maxItems: 100

  - `"chat"`

  - `"chat_cowork_unified"`

  - `"claude-tag"`

  - `"claude_code"`

  - `"claude_design"`

  - `"claude_in_chrome"`

  - `"claude_meetings"`

  - `"cowork"`

  - `"office_agent"`

  - `"science"`

- `"rbac_group_ids[]": optional array of string`

  Filter to usage attributed to specific RBAC groups. Accepts tagged RBAC group IDs (`rbac_group_...`) or bare group UUIDs. A row matches when the user belonged to any of the listed groups on the (UTC) day the usage occurred; usage with no group attribution never matches.

  maxItems: 100

- `"slack_channel_ids[]": optional array of string`

  Filter to usage originating from specific Slack channels. Use `group_by[]=slack_channel_id` to break out per-channel values.

  maxItems: 100

- `"speeds[]": optional array of "fast" or "standard"`

  Filter to fast or standard inference mode. Use `group_by[]=speed` to break out per-mode values.

  maxItems: 100

  - `"fast"`

  - `"standard"`

- `"user_ids[]": optional array of string`

  Filter to specific users by tagged user ID.

  maxItems: 100

#### Headers

- `"anthropic-version": optional string`

  The version of the Claude API you want to use.

  Read more about versioning and our version history [here](https://platform.claude.com/docs/en/api/versioning?sdk=http).

#### Returns

- `data: array of BetaAnalyticsCostUsersItem`

  Rows for this page, ranked by `order_by` in the `order` direction. One row per user, or several per user when `group_by[]` or `bucket_width` breaks that user's usage or cost out across rows. Rows split out by `cost_type` or `token_type` (cost endpoint only) stay adjacent and are ranked as one unit.

  - `actor: BetaAnalyticsUserActor`

    The user this row's usage or cost is attributed to. Always a `user_actor`.

    - `BetaAnalyticsUserActor object`

      - `type: "user_actor"`

        Actor type. Always `"user_actor"`.

      - `deleted: boolean`

        True when the account has been deleted, or when the user is no longer a member of the organization or its associated organizations (for example, their membership was removed or they were deprovisioned via your identity provider). `email_address` and `name` follow the rules described on those fields. The `user_id` is still populated for reconciliation.

      - `email_address: string or null`

        The user's email address, including for most users who are no longer members of the organization or its associated organizations. Null when the account has been deleted and for system-minted service accounts, which have no person's mailbox behind them (check `name`). Can also be withheld (null) for a user who is no longer a member.

      - `name: string or null`

        The user's full name. Null when the user has not set a name. Returns `"Deleted User"` when the account itself has been deleted, or when the user is no longer a member of the organization or its associated organizations and the organization has chosen to hide the names of removed users. Otherwise, the name stays populated for removed users, unless `email_address` is withheld. The name is then null too. Rows for system-minted service accounts render the service name (for example, `"Claude Security"`) or null.

      - `user_id: string`

        Tagged user ID.

  - `amount: string`

    Amount (post-discount, pre-credit) in fractional cents (minor units).

  - `claude_tag_category: BetaAnalyticsClaudeTagCategory or null`

    Claude Tag (Claude in Slack) spend category: `engaged` (a person addressed Claude in a channel or thread), `proactive` (Claude responded without being addressed), `scheduled` (a scheduled routine ran), `monitoring` (Claude watching a channel it was asked to monitor), or `dm` (direct messages with Claude). Populated only when `claude_tag_category` is in `group_by[]`; null for usage that is not Claude Tag. New categories may be added over time.

    - `"dm"`

    - `"engaged"`

    - `"monitoring"`

    - `"proactive"`

    - `"scheduled"`

  - `claude_tag_user_id: string or null`

    Slack user ID (for example `U0123ABCDEF`) of the member the Claude Tag (Claude in Slack) usage is attributed to, not a claude.ai user ID. Populated only when `claude_tag_user_id` is in `group_by[]`; null for usage that is not Claude Tag and for Claude Tag usage that is not attributed to a single user (for example `monitoring`, and `proactive` usage Claude initiated), so per-user rows can sum to less than the Claude Tag total. Cannot be combined with `group_by[]=rbac_group_id` or the `rbac_group_ids[]` filter.

  - `context_window: BetaAnalyticsContextWindow or null`

    Context-window pricing tier of the usage or cost. Null unless `context_window` is in `group_by[]`; it can also be null on grouped rows with no context-window tier, such as code execution.

    - `"0-200k"`

    - `"200k-1M"`

  - `cost_type: BetaAnalyticsCostType or null`

    Cost component breakdown; null when returning the combined total.

    - `"code_execution"`

    - `"tokens"`

    - `"web_search"`

  - `currency: string`

    Currency code for the cost amount. Currently always `"USD"`.

    default: USD

  - `ending_at: string or null`

    End of the row's UTC time bucket (exclusive), as an RFC 3339 timestamp; equal to `starting_at` plus one `bucket_width`. Null unless `bucket_width` is set.

    format: date-time

  - `inference_geo: "global" or "us" or null`

    Inference region of the usage or cost. Null unless `inference_geo` is in `group_by[]`; it can also be null on grouped rows where the region is not set (the rows that `inference_geos[]=not_available` matches).

    - `"global"`

    - `"us"`

  - `list_amount: string`

    List-price amount (pre-discount) in fractional cents.

  - `model: string or null`

    Model that produced the usage or cost, as a model name in the form the `models[]` filter accepts (for example, `claude-opus-5-5`). Null unless `model` is in `group_by[]`; it can also be null on grouped rows whose usage or cost is not attributed to a specific model, such as code execution or some flat fees.

  - `product: string or null`

    Product surface that produced the usage or cost. Null unless product is in `group_by[]`; it can also be null on grouped rows whose usage cannot be attributed to a known surface. Values include `chat`, `claude_code`, `cowork`, `office_agent`, `claude_in_chrome`, `claude_design`, `claude-tag`, `chat_cowork_unified`, `claude_meetings`, and `science`. `claude-tag` is Claude Tag, the Claude product in Slack. `chat_cowork_unified` is Chat and Cowork unified, Cowork's features inside claude.ai chat: chat and Cowork usage by a member who has it turned on is reported under this value instead of `chat` or `cowork`. It is accepted as a filter only where Chat and Cowork unified is available. `claude_meetings` is work that Claude Meetings runs for the organization rather than for a user account. Some of that work is reported under `claude_code` instead, including work from before the organization's reports began to show `claude_meetings`. Other Claude Meetings usage, such as Claude using a member's connectors in a meeting, is reported as a member's own usage and not under `claude_meetings`. `science` is Claude Science. Use of the Claude Science plugin in chat and Cowork can be reported under `chat`, `cowork`, or `chat_cowork_unified` instead. `cc_security_autopatch` is work that Claude Security runs for the organization. Some unattributed usage is reported as "other".

  - `rbac_group_id: string or null`

    RBAC group (team) the usage is attributed to, in the public tagged `rbac_group_...` spelling — the same spelling the activity resources use for this key, so the same team has one id across resources and it round-trips as an `rbac_group_ids[]` filter value. Populated only when `rbac_group_id` is in `group_by[]`. Any-membership semantics: a user in several groups contributes their full usage to each of those groups' rows, so the named-group rows overlap and their sum can exceed the org total. A null value is the single unassigned row: users in no group on that (UTC) day. For the true org total, run the same query without `group_by[]`.

  - `requests: number or null`

    Number of API requests in this row's scope. Null when `group_by` includes `cost_type` or `token_type` (the count has no per-component attribution; read it from the ungrouped response). For sandbox / code-execution events, this counts execution spans rather than HTTP requests (these rows surface with `product: null`).

  - `slack_channel_id: string or null`

    Slack channel the usage originated from. Populated only when `slack_channel_id` is in `group_by[]`; null for usage outside Slack, for some Claude Tag usage that has no channel recorded, and for usage recorded before channel attribution was enabled.

  - `speed: "fast" or "standard" or null`

    Inference speed mode of the usage or cost: `fast` or `standard`. Null unless `speed` is in `group_by[]`.

    - `"fast"`

    - `"standard"`

  - `starting_at: string or null`

    Start of the row's UTC time bucket (inclusive), as an RFC 3339 timestamp. Null unless `bucket_width` is set; without `bucket_width`, each row aggregates the requested range with `starting_at` and `ending_at` each rounded down to the hour.

    format: date-time

  - `token_type: BetaAnalyticsTokenType or null`

    Token type when `cost_type` is `tokens`; null otherwise.

    - `"cache_creation.ephemeral_1h_input_tokens"`

    - `"cache_creation.ephemeral_5m_input_tokens"`

    - `"cache_read_input_tokens"`

    - `"output_tokens"`

    - `"uncached_input_tokens"`

- `data_refreshed_at: string or null`

  RFC 3339 timestamp of the export this response was served from. Null when no export yet covers any part of the requested range, in which case `data` is empty. Data beyond this watermark is incomplete; for stable results, set `ending_at` to this value or earlier. Data is typically refreshed every 4 hours. Values can be revised as late events arrive and reconciliation runs, until about 7 days after the end of the calendar month the usage falls in; for example, values for October 1 can change until about November 7.

  format: date-time

- `has_more: boolean`

  Whether another page is available. When true, pass `next_page` as the `page` parameter to fetch it.

- `next_page: string or null`

  Opaque cursor for the next page, or null when `has_more` is false. Pass it as the `page` parameter, keeping the other parameters unchanged. A cursor can expire after the underlying data refreshes; the request then returns HTTP 410 and pagination must restart from the first page.

- `organization_id: string`

  ID of the Organization.

#### Example

```bash
curl -G https://api.anthropic.com/v1/organizations/analytics/user_cost_report \
    -H 'anthropic-version: 2026-10-21' \
    -H "Authorization: Bearer $ANTHROPIC_API_KEY" \
    -d 'starting_at=2026-09-01T00:00:00Z'
```

##### Response (200)

```json
{
  "data": [
    {
      "actor": {
        "deleted": true,
        "email_address": "jane@example.com",
        "name": "Jane Smith",
        "type": "user_actor",
        "user_id": "user_01AbCdEfGhIjKlMnOpQrSt"
      },
      "amount": "41280.000000",
      "claude_tag_category": "dm",
      "claude_tag_user_id": "U0123ABCDEF",
      "context_window": "0-200k",
      "cost_type": "code_execution",
      "currency": "USD",
      "ending_at": "2019-12-27T18:11:19.117Z",
      "inference_geo": "global",
      "list_amount": "51600.000000",
      "model": "claude-opus-5-5",
      "product": "chat",
      "rbac_group_id": "rbac_group_012rppKaSVsmTo6NqRDXQXNF",
      "requests": 128,
      "slack_channel_id": "C0123ABCDEF",
      "speed": "fast",
      "starting_at": "2019-12-27T18:11:19.117Z",
      "token_type": "cache_creation.ephemeral_1h_input_tokens"
    }
  ],
  "data_refreshed_at": "2019-12-27T18:11:19.117Z",
  "has_more": true,
  "next_page": "next_page",
  "organization_id": "org_013FP9SaFPBg7Kw7fetjn6cF"
}
```

## Organization › Spend Limits

### Set Spend Limit

**POST** `/v1/organizations/spend_limits`

Set a spend limit.

Upsert keyed on (scope, period): setting a limit that already exists
overwrites it in place. A Claude Enterprise organization sets `user`
limits. Its seat-tier, group, and organization-level defaults are configured
in claude.ai. A Claude Console organization sets `organization` and
`workspace` limits, which are monthly and always carry an amount. Setting those
limits is in an early access preview. To request access, contact your
Anthropic account team.

#### Headers

- `"anthropic-version": optional string`

  The version of the Claude API you want to use.

  Read more about versioning and our version history [here](https://platform.claude.com/docs/en/api/versioning?sdk=http).

- `"anthropic-beta": optional array of AnthropicBeta`

  Optional header to specify the beta version(s) you want to use.

  - `string`

  - `"computer-use-2024-10-22"`

  - `"computer-use-2025-01-24"`

  - `"output-128k-2025-02-19"`

  - `"mcp-client-2025-04-04"`

  - `"mcp-client-2025-11-20"`

  - `"dev-full-thinking-2025-05-14"`

  - `"interleaved-thinking-2025-05-14"`

  - `"code-execution-2025-05-22"`

  - `"context-1m-2025-08-07"`

  - `"context-management-2025-06-27"`

  - `"model-context-window-exceeded-2025-08-26"`

  - `"fast-mode-2026-02-01"`

  - `"output-300k-2026-03-24"`

  - `"user-profiles-2026-03-24"`

  - `"user-profiles-2026-08-18"`

  - `"user-profiles-2026-09-04"`

  - `"advisor-tool-2026-03-01"`

  - `"managed-agents-2026-04-01"`

  - `"dreaming-2026-04-21"`

  - `"thinking-token-count-2026-05-13"`

  - `"server-side-fallback-2026-06-01"`

  - `"server-side-fallback-2026-07-01"`

  - `"fallback-credit-2026-06-01"`

  - `"fallback-credit-2026-07-01"`

  - `"agent-memory-2026-07-22"`

  - `"mid-conversation-tool-changes-2026-07-01"`

  - `"compact-2026-01-12"`

  - `"computer-use-2025-11-24"`

  - `"mcp-tunnels-2026-06-22"`

  - `"structured-outputs-2025-11-13"`

  - `"task-budgets-2026-03-13"`

  - `"thinking-display-updates-2026-08-18"`

  - `"mid-conversation-output-config-2026-07-01"`

  - `"thinking-binding-controls-2026-08-01"`

  - `"mid-conversation-system-clear-at-2026-08-21"`

  - `"compact-2026-09-04"`

  - `"inline-tools-2026-09-15"`

  - `"mcp-client-2026-09-15"`

  - `"ce-plugins-2026-09-01"`

  - `"spend-limit-reads-2026-09-26"`

  - `"telemetry-destinations-2026-08-11"`

  - `"webhooks-2026-10-07"`

  - `"admin-user-sign-out-2026-10-08"`

  - `"message-threads-2026-08-12"`

  - `"analytics-usage-cost-2026-08-24"`

  - `"experimental-claude-tag-2026-10-21"`

  - `"admin-ip-allowlist-2026-10-22"`

  - `"ce-claude-code-managed-settings-2026-10-06"`

  - `"ce-connectors-2026-09-16"`

  - `"ce-project-tags-2026-10-09"`

  - `"efs-2026-10-01"`

  - `"google-managed-data-controls-2026-09-01"`

  - `"mcp-client-2026-11-21"`

  - `"platform-efs-attestation-2026-11-05"`

  - `"resumption-2026-10-08"`

  - `"thinking-display-titles-2026-12-01"`

  - `"user-profiles-billing-2026-10-01"`

#### Body parameters

- `amount: string or null`

  Limit amount as a non-negative integer decimal string in the minor unit of the organization's billing currency (cents for USD): "50000" is $500.00. `null` sets an explicit no-limit override for this scope and `period` only — each period resolves independently, so caps for other periods still apply.

- `scope: BetaSpendLimitUserScope or BetaSpendLimitOrganizationScope or BetaSpendLimitWorkspaceScope`

  What the limit applies to. Claude Enterprise organizations set `user` limits. Claude Console organizations set `organization` and `workspace` limits. Any other combination returns 400. Setting `organization` and `workspace` limits through the API is in an early access preview. To request access, contact your Anthropic account team.

  - `BetaSpendLimitUserScope object`

    Scope selecting a single member of the organization.

    - `type: "user"`

      Scope type. Always `user` for this scope.

      default: user

    - `user_id: string`

      Tagged ID of the member the spend limit applies to.

  - `BetaSpendLimitOrganizationScope object`

    - `type: "organization"`

      default: organization

  - `BetaSpendLimitWorkspaceScope object`

    Scope selecting one workspace of a Claude Console organization.

    - `type: "workspace"`

      Scope type. Always `workspace` for this scope.

      default: workspace

    - `workspace_id: string`

      Tagged ID of the workspace the spend limit applies to.

- `period: optional BetaSpendLimitPeriod`

  - `"daily"`

  - `"monthly"`

  - `"weekly"`

#### Returns

- `BetaSpendLimit object`

  A configured spend limit: a cap on metered spend for one scope and period.

  - `type: "spend_limit"`

    Object type. Always `spend_limit`.

    default: spend_limit

  - `id: string`

    Unique tagged ID of the spend limit (`spl_...`).

  - `amount: string or null`

    Limit amount as a non-negative integer decimal string in the minor unit of `currency` (cents for USD): "50000" is $500.00. `null` means no numeric cap is configured at this scope — see the effective report for whether a limit applies.

  - `auto_raise: BetaSpendLimitAutoRaise or null`

    Read-only. The automatic raise on this limit, or `null` if it has none. Only a Claude Enterprise member's per-user limit can have one. The raise is set when the member's spend-limit increase request is approved automatically, and Anthropic reverts the limit some time after the raise's `expires_at`. Setting the limit to a different amount before the revert, through this API or in claude.ai, ends the raise for good: this field becomes `null` and the limit is not reverted, even if a later write sets the raised amount again. Setting the same amount leaves the raise in place, and the limit still reverts. A later period's automatic approval can start a new raise on the same limit.

    - `expires_at: string`

      RFC 3339 datetime at which the raise expires: the start of the limit's next period. The limit keeps the raised amount until Anthropic reverts it some time later, so this can be in the past.

      format: date-time

    - `reverts_to: BetaSpendLimitAutoRaiseRevertsTo`

      What the revert does: restore the member's earlier per-user amount, or remove this limit so an inherited one applies again.

      - `BetaSpendLimitAutoRaiseRevertsToAmount object`

        The member had a per-user limit before the raise. The revert restores
        this amount.

        - `type: "amount"`

          Always `amount` for this variant.

          default: amount

        - `amount: string`

          The per-user limit the member had before the raise, as a non-negative integer decimal string in the minor unit of the limit's `currency`.

      - `BetaSpendLimitAutoRaiseRevertsToInherited object`

        The member had no per-user limit for this period before the raise. The
        revert removes this limit, and any inherited limit applies again.

        - `type: "inherited"`

          Always `inherited` for this variant.

          default: inherited

    - `spend_limit_increase_request_id: string`

      Tagged ID (`slir_...`) of the spend-limit increase request whose automatic approval set this limit.

  - `created_at: string`

    RFC 3339 datetime at which the spend limit was created.

    format: date-time

  - `currency: string`

    ISO 4217 code of the organization's billing currency; the unit for `amount`.

  - `is_enabled: boolean`

    Read-only. `false` when extra usage is switched off for this organization (`organization` limit); `amount` is kept and applies again when it's switched back on. Always `true` for other limits.

  - `period: BetaSpendLimitPeriod`

    Length of the window the limit resets over. `amount` caps spend within each period.

    - `"daily"`

    - `"monthly"`

    - `"weekly"`

  - `scope: BetaSpendLimitUserScope or BetaSpendLimitSeatTierScope or BetaSpendLimitRBACGroupScope or 4 more`

    What the limit applies to. A tagged union on `type`; each variant carries the identifier for its scope.

    - `BetaSpendLimitUserScope object`

      Scope selecting a single member of the organization.

      - `type: "user"`

        Scope type. Always `user` for this scope.

        default: user

      - `user_id: string`

        Tagged ID of the member the spend limit applies to.

    - `BetaSpendLimitSeatTierScope object`

      - `type: "seat_tier"`

        default: seat_tier

      - `seat_tier: string`

    - `BetaSpendLimitRBACGroupScope object`

      - `type: "rbac_group"`

        default: rbac_group

      - `rbac_group_id: string`

    - `BetaSpendLimitOrganizationServiceScope object`

      - `type: "organization_service"`

        default: organization_service

      - `service: string`

    - `BetaSpendLimitOrganizationScope object`

      - `type: "organization"`

        default: organization

    - `BetaSpendLimitWorkspaceScope object`

      Scope selecting one workspace of a Claude Console organization.

      - `type: "workspace"`

        Scope type. Always `workspace` for this scope.

        default: workspace

      - `workspace_id: string`

        Tagged ID of the workspace the spend limit applies to.

    - `BetaSpendLimitUsageTierScope object`

      Scope of the monthly spend cap Anthropic sets for a Claude Console
      organization from its usage tier, or a higher cap Anthropic granted the
      organization. Read-only; its `created_at` and `updated_at` are the
      organization's creation time, so `amount` can change while `updated_at` stays
      the same.

      - `type: "usage_tier"`

        Scope type. Always `usage_tier` for this scope.

        default: usage_tier

  - `updated_at: string`

    RFC 3339 datetime at which the spend limit was last modified.

    format: date-time

#### Errors

Any method can also return the general [HTTP errors](https://platform.claude.com/docs/en/api/errors?sdk=http).

Each code below is the value of `error.details.error_code` in the response body.

- `sandbox_egress_restricted` (HTTP status 403)

  The request came from a Claude sandbox with restricted network access, which is not allowed to make this request. Send it from outside the sandbox, or from a sandbox with unrestricted network access.

- `spend_limits_admin_api_writes_not_enabled` (HTTP status 403)

  The organization cannot retrieve, set or delete spend limits with an Admin API credential.

#### Example

```bash
curl https://api.anthropic.com/v1/organizations/spend_limits \
    -H 'Content-Type: application/json' \
    -H 'anthropic-version: 2026-10-21' \
    -H "Authorization: Bearer $ANTHROPIC_API_KEY" \
    -d '{
          "amount": "50000",
          "scope": {
            "type": "user",
            "user_id": "user_01WxYzAbCdEfGhJkMnPqRsTu"
          },
          "period": "monthly"
        }'
```

##### Response (200)

```json
{
  "id": "id",
  "amount": "50000",
  "auto_raise": {
    "expires_at": "2019-12-27T18:11:19.117Z",
    "reverts_to": {
      "amount": "50000",
      "type": "amount"
    },
    "spend_limit_increase_request_id": "spend_limit_increase_request_id"
  },
  "created_at": "2019-12-27T18:11:19.117Z",
  "currency": "USD",
  "is_enabled": true,
  "period": "daily",
  "scope": {
    "type": "user",
    "user_id": "user_01WxYzAbCdEfGhJkMnPqRsTu"
  },
  "type": "spend_limit",
  "updated_at": "2019-12-27T18:11:19.117Z"
}
```

### Get Spend Limit

**GET** `/v1/organizations/spend_limits/{spend_limit_id}`

Retrieve a spend limit by ID.

#### Path parameters

- `spend_limit_id: string`

  ID of the Spend Limit.

#### Headers

- `"anthropic-version": optional string`

  The version of the Claude API you want to use.

  Read more about versioning and our version history [here](https://platform.claude.com/docs/en/api/versioning?sdk=http).

#### Returns

- `BetaSpendLimit object`

  A configured spend limit: a cap on metered spend for one scope and period.

  - `type: "spend_limit"`

    Object type. Always `spend_limit`.

    default: spend_limit

  - `id: string`

    Unique tagged ID of the spend limit (`spl_...`).

  - `amount: string or null`

    Limit amount as a non-negative integer decimal string in the minor unit of `currency` (cents for USD): "50000" is $500.00. `null` means no numeric cap is configured at this scope — see the effective report for whether a limit applies.

  - `auto_raise: BetaSpendLimitAutoRaise or null`

    Read-only. The automatic raise on this limit, or `null` if it has none. Only a Claude Enterprise member's per-user limit can have one. The raise is set when the member's spend-limit increase request is approved automatically, and Anthropic reverts the limit some time after the raise's `expires_at`. Setting the limit to a different amount before the revert, through this API or in claude.ai, ends the raise for good: this field becomes `null` and the limit is not reverted, even if a later write sets the raised amount again. Setting the same amount leaves the raise in place, and the limit still reverts. A later period's automatic approval can start a new raise on the same limit.

    - `expires_at: string`

      RFC 3339 datetime at which the raise expires: the start of the limit's next period. The limit keeps the raised amount until Anthropic reverts it some time later, so this can be in the past.

      format: date-time

    - `reverts_to: BetaSpendLimitAutoRaiseRevertsTo`

      What the revert does: restore the member's earlier per-user amount, or remove this limit so an inherited one applies again.

      - `BetaSpendLimitAutoRaiseRevertsToAmount object`

        The member had a per-user limit before the raise. The revert restores
        this amount.

        - `type: "amount"`

          Always `amount` for this variant.

          default: amount

        - `amount: string`

          The per-user limit the member had before the raise, as a non-negative integer decimal string in the minor unit of the limit's `currency`.

      - `BetaSpendLimitAutoRaiseRevertsToInherited object`

        The member had no per-user limit for this period before the raise. The
        revert removes this limit, and any inherited limit applies again.

        - `type: "inherited"`

          Always `inherited` for this variant.

          default: inherited

    - `spend_limit_increase_request_id: string`

      Tagged ID (`slir_...`) of the spend-limit increase request whose automatic approval set this limit.

  - `created_at: string`

    RFC 3339 datetime at which the spend limit was created.

    format: date-time

  - `currency: string`

    ISO 4217 code of the organization's billing currency; the unit for `amount`.

  - `is_enabled: boolean`

    Read-only. `false` when extra usage is switched off for this organization (`organization` limit); `amount` is kept and applies again when it's switched back on. Always `true` for other limits.

  - `period: BetaSpendLimitPeriod`

    Length of the window the limit resets over. `amount` caps spend within each period.

    - `"daily"`

    - `"monthly"`

    - `"weekly"`

  - `scope: BetaSpendLimitUserScope or BetaSpendLimitSeatTierScope or BetaSpendLimitRBACGroupScope or 4 more`

    What the limit applies to. A tagged union on `type`; each variant carries the identifier for its scope.

    - `BetaSpendLimitUserScope object`

      Scope selecting a single member of the organization.

      - `type: "user"`

        Scope type. Always `user` for this scope.

        default: user

      - `user_id: string`

        Tagged ID of the member the spend limit applies to.

    - `BetaSpendLimitSeatTierScope object`

      - `type: "seat_tier"`

        default: seat_tier

      - `seat_tier: string`

    - `BetaSpendLimitRBACGroupScope object`

      - `type: "rbac_group"`

        default: rbac_group

      - `rbac_group_id: string`

    - `BetaSpendLimitOrganizationServiceScope object`

      - `type: "organization_service"`

        default: organization_service

      - `service: string`

    - `BetaSpendLimitOrganizationScope object`

      - `type: "organization"`

        default: organization

    - `BetaSpendLimitWorkspaceScope object`

      Scope selecting one workspace of a Claude Console organization.

      - `type: "workspace"`

        Scope type. Always `workspace` for this scope.

        default: workspace

      - `workspace_id: string`

        Tagged ID of the workspace the spend limit applies to.

    - `BetaSpendLimitUsageTierScope object`

      Scope of the monthly spend cap Anthropic sets for a Claude Console
      organization from its usage tier, or a higher cap Anthropic granted the
      organization. Read-only; its `created_at` and `updated_at` are the
      organization's creation time, so `amount` can change while `updated_at` stays
      the same.

      - `type: "usage_tier"`

        Scope type. Always `usage_tier` for this scope.

        default: usage_tier

  - `updated_at: string`

    RFC 3339 datetime at which the spend limit was last modified.

    format: date-time

#### Errors

Any method can also return the general [HTTP errors](https://platform.claude.com/docs/en/api/errors?sdk=http).

Each code below is the value of `error.details.error_code` in the response body.

- `spend_limits_admin_api_writes_not_enabled` (HTTP status 403)

  The organization cannot retrieve, set or delete spend limits with an Admin API credential.

#### Example

```bash
curl https://api.anthropic.com/v1/organizations/spend_limits/$SPEND_LIMIT_ID \
    -H 'anthropic-version: 2026-10-21' \
    -H "Authorization: Bearer $ANTHROPIC_API_KEY"
```

##### Response (200)

```json
{
  "id": "id",
  "amount": "50000",
  "auto_raise": {
    "expires_at": "2019-12-27T18:11:19.117Z",
    "reverts_to": {
      "amount": "50000",
      "type": "amount"
    },
    "spend_limit_increase_request_id": "spend_limit_increase_request_id"
  },
  "created_at": "2019-12-27T18:11:19.117Z",
  "currency": "USD",
  "is_enabled": true,
  "period": "daily",
  "scope": {
    "type": "user",
    "user_id": "user_01WxYzAbCdEfGhJkMnPqRsTu"
  },
  "type": "spend_limit",
  "updated_at": "2019-12-27T18:11:19.117Z"
}
```

### Delete Spend Limit

**DELETE** `/v1/organizations/spend_limits/{spend_limit_id}`

Delete a spend limit.

For a Claude Enterprise organization, this deletes a per-user override, and
the member falls back to any inherited spend limit at that period. Its
seat-tier, group, and organization-level rows cannot be deleted via this
endpoint. A Claude Console organization deletes its organization and
workspace limits, but not its `usage_tier` limit. Deleting organization and
workspace limits through the API is in an early access preview.

#### Path parameters

- `spend_limit_id: string`

  ID of the Spend Limit.

#### Headers

- `"anthropic-version": optional string`

  The version of the Claude API you want to use.

  Read more about versioning and our version history [here](https://platform.claude.com/docs/en/api/versioning?sdk=http).

#### Returns

- `type: "spend_limit_deleted"`

  default: spend_limit_deleted

- `spend_limit_id: string`

  ID of the deleted spend limit.

- `id: string`

  **Deprecated**: Use `spend_limit_id` instead; `id` always has the same value.

#### Errors

Any method can also return the general [HTTP errors](https://platform.claude.com/docs/en/api/errors?sdk=http).

Each code below is the value of `error.details.error_code` in the response body.

- `sandbox_egress_restricted` (HTTP status 403)

  The request came from a Claude sandbox with restricted network access, which is not allowed to make this request. Send it from outside the sandbox, or from a sandbox with unrestricted network access.

- `spend_limits_admin_api_writes_not_enabled` (HTTP status 403)

  The organization cannot retrieve, set or delete spend limits with an Admin API credential.

#### Example

```bash
curl https://api.anthropic.com/v1/organizations/spend_limits/$SPEND_LIMIT_ID \
    -X DELETE \
    -H 'anthropic-version: 2026-10-21' \
    -H "Authorization: Bearer $ANTHROPIC_API_KEY"
```

##### Response (200)

```json
{
  "id": "id",
  "spend_limit_id": "spend_limit_id",
  "type": "spend_limit_deleted"
}
```

### List Spend Limits

**GET** `/v1/organizations/spend_limits`

List the organization's spend limits.

A Claude Console organization's limits, including any read-only `usage_tier`
limit, come newest first. Listing them is in an early access preview. To
request access, contact your Anthropic account team. A Claude Enterprise
organization's limits are grouped by scope type, in the order `organization`,
`seat_tier`, `rbac_group`, `organization_service`, `user`; within a type they
come in a fixed order that is not creation order.

#### Query parameters

- `limit: optional number`

  Maximum number of limits per page. Defaults to `20`.

  default: 20, minimum: 1, maximum: 1000

- `page: optional string`

  Opaque cursor from a previous response's `next_page` field.

- `"scope_type[]": optional array of "organization" or "organization_service" or "rbac_group" or 4 more`

  Return only limits with these scope types. Omit for all. A scope type that doesn't apply to the organization gets a 400 error.

  maxItems: 100

  - `"organization"`

  - `"organization_service"`

  - `"rbac_group"`

  - `"seat_tier"`

  - `"usage_tier"`

  - `"user"`

  - `"workspace"`

- `workspace_id: optional string`

  Return only the limits whose `scope.workspace_id` is this workspace (`wrkspc_...`). Claude Console organizations only; other organizations get a 400 error.

#### Headers

- `"anthropic-version": optional string`

  The version of the Claude API you want to use.

  Read more about versioning and our version history [here](https://platform.claude.com/docs/en/api/versioning?sdk=http).

- `"anthropic-beta": array of AnthropicBeta`

  This endpoint is in beta: requests must send `spend-limit-reads-2026-09-26` in this header.

  - `string`

  - `"computer-use-2024-10-22"`

  - `"computer-use-2025-01-24"`

  - `"output-128k-2025-02-19"`

  - `"mcp-client-2025-04-04"`

  - `"mcp-client-2025-11-20"`

  - `"dev-full-thinking-2025-05-14"`

  - `"interleaved-thinking-2025-05-14"`

  - `"code-execution-2025-05-22"`

  - `"context-1m-2025-08-07"`

  - `"context-management-2025-06-27"`

  - `"model-context-window-exceeded-2025-08-26"`

  - `"fast-mode-2026-02-01"`

  - `"output-300k-2026-03-24"`

  - `"user-profiles-2026-03-24"`

  - `"user-profiles-2026-08-18"`

  - `"user-profiles-2026-09-04"`

  - `"advisor-tool-2026-03-01"`

  - `"managed-agents-2026-04-01"`

  - `"dreaming-2026-04-21"`

  - `"thinking-token-count-2026-05-13"`

  - `"server-side-fallback-2026-06-01"`

  - `"server-side-fallback-2026-07-01"`

  - `"fallback-credit-2026-06-01"`

  - `"fallback-credit-2026-07-01"`

  - `"agent-memory-2026-07-22"`

  - `"mid-conversation-tool-changes-2026-07-01"`

  - `"compact-2026-01-12"`

  - `"computer-use-2025-11-24"`

  - `"mcp-tunnels-2026-06-22"`

  - `"structured-outputs-2025-11-13"`

  - `"task-budgets-2026-03-13"`

  - `"thinking-display-updates-2026-08-18"`

  - `"mid-conversation-output-config-2026-07-01"`

  - `"thinking-binding-controls-2026-08-01"`

  - `"mid-conversation-system-clear-at-2026-08-21"`

  - `"compact-2026-09-04"`

  - `"inline-tools-2026-09-15"`

  - `"mcp-client-2026-09-15"`

  - `"ce-plugins-2026-09-01"`

  - `"spend-limit-reads-2026-09-26"`

  - `"telemetry-destinations-2026-08-11"`

  - `"webhooks-2026-10-07"`

  - `"admin-user-sign-out-2026-10-08"`

  - `"message-threads-2026-08-12"`

  - `"analytics-usage-cost-2026-08-24"`

  - `"experimental-claude-tag-2026-10-21"`

  - `"admin-ip-allowlist-2026-10-22"`

  - `"ce-claude-code-managed-settings-2026-10-06"`

  - `"ce-connectors-2026-09-16"`

  - `"ce-project-tags-2026-10-09"`

  - `"efs-2026-10-01"`

  - `"google-managed-data-controls-2026-09-01"`

  - `"mcp-client-2026-11-21"`

  - `"platform-efs-attestation-2026-11-05"`

  - `"resumption-2026-10-08"`

  - `"thinking-display-titles-2026-12-01"`

  - `"user-profiles-billing-2026-10-01"`

#### Returns

- `data: array of BetaSpendLimit`

  - `type: "spend_limit"`

    Object type. Always `spend_limit`.

    default: spend_limit

  - `id: string`

    Unique tagged ID of the spend limit (`spl_...`).

  - `amount: string or null`

    Limit amount as a non-negative integer decimal string in the minor unit of `currency` (cents for USD): "50000" is $500.00. `null` means no numeric cap is configured at this scope — see the effective report for whether a limit applies.

  - `auto_raise: BetaSpendLimitAutoRaise or null`

    Read-only. The automatic raise on this limit, or `null` if it has none. Only a Claude Enterprise member's per-user limit can have one. The raise is set when the member's spend-limit increase request is approved automatically, and Anthropic reverts the limit some time after the raise's `expires_at`. Setting the limit to a different amount before the revert, through this API or in claude.ai, ends the raise for good: this field becomes `null` and the limit is not reverted, even if a later write sets the raised amount again. Setting the same amount leaves the raise in place, and the limit still reverts. A later period's automatic approval can start a new raise on the same limit.

    - `expires_at: string`

      RFC 3339 datetime at which the raise expires: the start of the limit's next period. The limit keeps the raised amount until Anthropic reverts it some time later, so this can be in the past.

      format: date-time

    - `reverts_to: BetaSpendLimitAutoRaiseRevertsTo`

      What the revert does: restore the member's earlier per-user amount, or remove this limit so an inherited one applies again.

      - `BetaSpendLimitAutoRaiseRevertsToAmount object`

        The member had a per-user limit before the raise. The revert restores
        this amount.

        - `type: "amount"`

          Always `amount` for this variant.

          default: amount

        - `amount: string`

          The per-user limit the member had before the raise, as a non-negative integer decimal string in the minor unit of the limit's `currency`.

      - `BetaSpendLimitAutoRaiseRevertsToInherited object`

        The member had no per-user limit for this period before the raise. The
        revert removes this limit, and any inherited limit applies again.

        - `type: "inherited"`

          Always `inherited` for this variant.

          default: inherited

    - `spend_limit_increase_request_id: string`

      Tagged ID (`slir_...`) of the spend-limit increase request whose automatic approval set this limit.

  - `created_at: string`

    RFC 3339 datetime at which the spend limit was created.

    format: date-time

  - `currency: string`

    ISO 4217 code of the organization's billing currency; the unit for `amount`.

  - `is_enabled: boolean`

    Read-only. `false` when extra usage is switched off for this organization (`organization` limit); `amount` is kept and applies again when it's switched back on. Always `true` for other limits.

  - `period: BetaSpendLimitPeriod`

    Length of the window the limit resets over. `amount` caps spend within each period.

    - `"daily"`

    - `"monthly"`

    - `"weekly"`

  - `scope: BetaSpendLimitUserScope or BetaSpendLimitSeatTierScope or BetaSpendLimitRBACGroupScope or 4 more`

    What the limit applies to. A tagged union on `type`; each variant carries the identifier for its scope.

    - `BetaSpendLimitUserScope object`

      Scope selecting a single member of the organization.

      - `type: "user"`

        Scope type. Always `user` for this scope.

        default: user

      - `user_id: string`

        Tagged ID of the member the spend limit applies to.

    - `BetaSpendLimitSeatTierScope object`

      - `type: "seat_tier"`

        default: seat_tier

      - `seat_tier: string`

    - `BetaSpendLimitRBACGroupScope object`

      - `type: "rbac_group"`

        default: rbac_group

      - `rbac_group_id: string`

    - `BetaSpendLimitOrganizationServiceScope object`

      - `type: "organization_service"`

        default: organization_service

      - `service: string`

    - `BetaSpendLimitOrganizationScope object`

      - `type: "organization"`

        default: organization

    - `BetaSpendLimitWorkspaceScope object`

      Scope selecting one workspace of a Claude Console organization.

      - `type: "workspace"`

        Scope type. Always `workspace` for this scope.

        default: workspace

      - `workspace_id: string`

        Tagged ID of the workspace the spend limit applies to.

    - `BetaSpendLimitUsageTierScope object`

      Scope of the monthly spend cap Anthropic sets for a Claude Console
      organization from its usage tier, or a higher cap Anthropic granted the
      organization. Read-only; its `created_at` and `updated_at` are the
      organization's creation time, so `amount` can change while `updated_at` stays
      the same.

      - `type: "usage_tier"`

        Scope type. Always `usage_tier` for this scope.

        default: usage_tier

  - `updated_at: string`

    RFC 3339 datetime at which the spend limit was last modified.

    format: date-time

- `next_page: string or null`

#### Errors

Any method can also return the general [HTTP errors](https://platform.claude.com/docs/en/api/errors?sdk=http).

Each code below is the value of `error.details.error_code` in the response body.

- `organization_type_not_supported` (HTTP status 400)

  The endpoint does not support the organization's type. Each endpoint's description says which organization types it supports.

#### Example

```bash
curl https://api.anthropic.com/v1/organizations/spend_limits \
    -H 'anthropic-version: 2026-10-21' \
    -H 'anthropic-beta: spend-limit-reads-2026-09-26' \
    -H "Authorization: Bearer $ANTHROPIC_API_KEY"
```

##### Response (200)

```json
{
  "data": [
    {
      "id": "id",
      "amount": "50000",
      "auto_raise": {
        "expires_at": "2019-12-27T18:11:19.117Z",
        "reverts_to": {
          "amount": "50000",
          "type": "amount"
        },
        "spend_limit_increase_request_id": "spend_limit_increase_request_id"
      },
      "created_at": "2019-12-27T18:11:19.117Z",
      "currency": "USD",
      "is_enabled": true,
      "period": "daily",
      "scope": {
        "type": "user",
        "user_id": "user_01WxYzAbCdEfGhJkMnPqRsTu"
      },
      "type": "spend_limit",
      "updated_at": "2019-12-27T18:11:19.117Z"
    }
  ],
  "next_page": "next_page"
}
```

## Organization › Spend Limits › Effective

### List Effective Spend Limits

**GET** `/v1/organizations/spend_limits/effective`

List each member's effective spend limit and period-to-date spend.

Returns one row per (member, period) the member resolves a spend limit
for, with the `source` scope the spend limit was inherited from.
Paginates by member, so a member's periods never split across pages.
Supported for Claude Enterprise organizations only, not for Claude Console
organizations.

#### Query parameters

- `limit: optional number`

  Maximum number of members per page. A member's period rows never split across pages, so a page may carry more rows than this. Defaults to `20`.

  default: 20, minimum: 1, maximum: 1000

- `page: optional string`

  Opaque cursor from a previous response's `next_page` field.

- `"period[]": optional array of BetaSpendLimitPeriod`

  Restrict the report to these limit periods. Omit to return one row per period each member resolves a spend limit for.

  maxItems: 3

  - `"daily"`

  - `"monthly"`

  - `"weekly"`

- `"user_ids[]": optional array of string`

  Restrict the report to these members, by tagged user ID (`user_...`). At most 100 entries.

  maxItems: 100

#### Headers

- `"anthropic-version": optional string`

  The version of the Claude API you want to use.

  Read more about versioning and our version history [here](https://platform.claude.com/docs/en/api/versioning?sdk=http).

#### Returns

- `data: array of BetaSpendSummary`

  - `actor: BetaSpendLimitUserActor or BetaSpendLimitScopedAPIKeyActor`

    - `BetaSpendLimitUserActor object`

      A user within the organization. `name` and `email_address` are
      null when the underlying account is unavailable or has been deleted;
      `deleted` is true only for deleted accounts.

      - `type: "user_actor"`

        Actor type. Always `user_actor`.

        default: user_actor

      - `deleted: boolean`

        True only when the underlying account has been deleted.

        default: false

      - `email_address: string or null`

        The user's email address. Null when the account is unavailable or has been deleted.

      - `name: string or null`

        The user's current display name. Null when the account is unavailable, has been deleted, or has no name set.

      - `user_id: string`

        Tagged ID of the user.

    - `BetaSpendLimitScopedAPIKeyActor object`

      A scoped Admin API key acting on behalf of the organization.

      - `type: "scoped_api_key_actor"`

        default: scoped_api_key_actor

      - `scoped_api_key_id: string`

  - `amount: string or null`

    Effective limit amount as a non-negative integer decimal string in the minor unit of `currency` (cents for USD). `null` means no limit applies for this row's `period` — each period resolves independently, so another period may still cap this member.

  - `auto_raise: BetaSpendLimitAutoRaise or null`

    The `auto_raise` of the limit that `spend_limit_id` identifies: `null` unless `source` is the member's own per-user limit (type `user`) and that limit has an automatic raise.

    - `expires_at: string`

      RFC 3339 datetime at which the raise expires: the start of the limit's next period. The limit keeps the raised amount until Anthropic reverts it some time later, so this can be in the past.

      format: date-time

    - `reverts_to: BetaSpendLimitAutoRaiseRevertsTo`

      What the revert does: restore the member's earlier per-user amount, or remove this limit so an inherited one applies again.

      - `BetaSpendLimitAutoRaiseRevertsToAmount object`

        The member had a per-user limit before the raise. The revert restores
        this amount.

        - `type: "amount"`

          Always `amount` for this variant.

          default: amount

        - `amount: string`

          The per-user limit the member had before the raise, as a non-negative integer decimal string in the minor unit of the limit's `currency`.

      - `BetaSpendLimitAutoRaiseRevertsToInherited object`

        The member had no per-user limit for this period before the raise. The
        revert removes this limit, and any inherited limit applies again.

        - `type: "inherited"`

          Always `inherited` for this variant.

          default: inherited

    - `spend_limit_increase_request_id: string`

      Tagged ID (`slir_...`) of the spend-limit increase request whose automatic approval set this limit.

  - `currency: string`

    ISO 4217 code of the organization's billing currency; the unit for `amount` and `period_to_date_spend`.

  - `period: BetaSpendLimitPeriod`

    Period this row's effective limit and spend are reported for.

    - `"daily"`

    - `"monthly"`

    - `"weekly"`

  - `period_to_date_spend: string`

    The member's spend so far in the current period, as a non-negative decimal string in the minor unit of `currency` (cents for USD). May carry fractional minor units up to three decimal places (e.g. `"12050.5"`) — metered usage is not rounded to whole cents. Reads as `"0"` when the spend reading is temporarily unavailable.

  - `scope: BetaSpendLimitUserScope or BetaSpendLimitSeatTierScope or BetaSpendLimitRBACGroupScope or 4 more`

    - `BetaSpendLimitUserScope object`

      Scope selecting a single member of the organization.

      - `type: "user"`

        Scope type. Always `user` for this scope.

        default: user

      - `user_id: string`

        Tagged ID of the member the spend limit applies to.

    - `BetaSpendLimitSeatTierScope object`

      - `type: "seat_tier"`

        default: seat_tier

      - `seat_tier: string`

    - `BetaSpendLimitRBACGroupScope object`

      - `type: "rbac_group"`

        default: rbac_group

      - `rbac_group_id: string`

    - `BetaSpendLimitOrganizationServiceScope object`

      - `type: "organization_service"`

        default: organization_service

      - `service: string`

    - `BetaSpendLimitOrganizationScope object`

      - `type: "organization"`

        default: organization

    - `BetaSpendLimitWorkspaceScope object`

      Scope selecting one workspace of a Claude Console organization.

      - `type: "workspace"`

        Scope type. Always `workspace` for this scope.

        default: workspace

      - `workspace_id: string`

        Tagged ID of the workspace the spend limit applies to.

    - `BetaSpendLimitUsageTierScope object`

      Scope of the monthly spend cap Anthropic sets for a Claude Console
      organization from its usage tier, or a higher cap Anthropic granted the
      organization. Read-only; its `created_at` and `updated_at` are the
      organization's creation time, so `amount` can change while `updated_at` stays
      the same.

      - `type: "usage_tier"`

        Scope type. Always `usage_tier` for this scope.

        default: usage_tier

  - `source: BetaSpendLimitUserScope or BetaSpendLimitSeatTierScope or BetaSpendLimitRBACGroupScope or 4 more`

    - `BetaSpendLimitUserScope object`

      Scope selecting a single member of the organization.

    - `BetaSpendLimitSeatTierScope object`

    - `BetaSpendLimitRBACGroupScope object`

    - `BetaSpendLimitOrganizationServiceScope object`

    - `BetaSpendLimitOrganizationScope object`

    - `BetaSpendLimitWorkspaceScope object`

      Scope selecting one workspace of a Claude Console organization.

    - `BetaSpendLimitUsageTierScope object`

      Scope of the monthly spend cap Anthropic sets for a Claude Console
      organization from its usage tier, or a higher cap Anthropic granted the
      organization. Read-only; its `created_at` and `updated_at` are the
      organization's creation time, so `amount` can change while `updated_at` stays
      the same.

  - `spend_limit_id: string`

- `next_page: string or null`

#### Errors

Any method can also return the general [HTTP errors](https://platform.claude.com/docs/en/api/errors?sdk=http).

Each code below is the value of `error.details.error_code` in the response body.

- `organization_type_not_supported` (HTTP status 400)

  The endpoint does not support the organization's type. Each endpoint's description says which organization types it supports.

#### Example

```bash
curl https://api.anthropic.com/v1/organizations/spend_limits/effective \
    -H 'anthropic-version: 2026-10-21' \
    -H "Authorization: Bearer $ANTHROPIC_API_KEY"
```

##### Response (200)

```json
{
  "data": [
    {
      "actor": {
        "deleted": true,
        "email_address": "email_address",
        "name": "name",
        "type": "user_actor",
        "user_id": "user_01WxYzAbCdEfGhJkMnPqRsTu"
      },
      "amount": "50000",
      "auto_raise": {
        "expires_at": "2019-12-27T18:11:19.117Z",
        "reverts_to": {
          "amount": "50000",
          "type": "amount"
        },
        "spend_limit_increase_request_id": "spend_limit_increase_request_id"
      },
      "currency": "USD",
      "period": "daily",
      "period_to_date_spend": "12050.5",
      "scope": {
        "type": "user",
        "user_id": "user_01WxYzAbCdEfGhJkMnPqRsTu"
      },
      "source": {
        "type": "user",
        "user_id": "user_01WxYzAbCdEfGhJkMnPqRsTu"
      },
      "spend_limit_id": "spend_limit_id"
    }
  ],
  "next_page": "next_page"
}
```

## Organization › Spend Limits › Increase Requests

### List Spend Limit Increase Requests

**GET** `/v1/organizations/spend_limit_increase_requests`

List spend limit increase requests, most recent first.

Pending requests include a live `spend_summary` for the requester.
Requests whose requester is no longer a member are excluded.

#### Query parameters

- `"actor_ids[]": optional array of string`

  Filter by requester, as `user_...` tagged IDs.

- `limit: optional number`

  default: 20, minimum: 1, maximum: 1000

- `page: optional string`

  Opaque cursor from a previous response's `next_page`.

- `"status[]": optional array of BetaSpendLimitIncreaseRequestStatus`

  Filter by status. Omit to return all.

  - `"approved"`

  - `"denied"`

  - `"pending"`

#### Headers

- `"anthropic-version": optional string`

  The version of the Claude API you want to use.

  Read more about versioning and our version history [here](https://platform.claude.com/docs/en/api/versioning?sdk=http).

#### Returns

- `data: array of BetaSpendLimitIncreaseRequest`

  - `type: "spend_limit_increase_request"`

    default: spend_limit_increase_request

  - `id: string`

  - `actor: BetaSpendLimitIncreaseRequestActor`

    Who submitted the increase request.

    - `BetaSpendLimitUserActor object`

      A user within the organization. `name` and `email_address` are
      null when the underlying account is unavailable or has been deleted;
      `deleted` is true only for deleted accounts.

      - `type: "user_actor"`

        Actor type. Always `user_actor`.

        default: user_actor

      - `deleted: boolean`

        True only when the underlying account has been deleted.

        default: false

      - `email_address: string or null`

        The user's email address. Null when the account is unavailable or has been deleted.

      - `name: string or null`

        The user's current display name. Null when the account is unavailable, has been deleted, or has no name set.

      - `user_id: string`

        Tagged ID of the user.

    - `BetaSpendLimitScopedAPIKeyActor object`

      A scoped Admin API key acting on behalf of the organization.

      - `type: "scoped_api_key_actor"`

        default: scoped_api_key_actor

      - `scoped_api_key_id: string`

  - `created_at: string`

    format: date-time

  - `period: BetaSpendLimitPeriod`

    - `"daily"`

    - `"monthly"`

    - `"weekly"`

  - `resolution: BetaSpendLimitIncreaseRequestResolution or null`

    How the request was resolved, or `null` while it is pending.

    - `BetaSpendLimitIncreaseRequestDecisionResolution object`

      The request was resolved in some way other than automatic approval: an
      approve or deny call to this API, an admin's action in claude.ai, or an
      action by Anthropic.

      - `type: "decision"`

        Always `decision` for this variant.

        default: decision

    - `BetaSpendLimitIncreaseRequestAutoApprovalResolution object`

      The request was approved automatically under the organization's
      auto-approval setting. The member's per-user limit for the request's
      `period` was raised by a fixed amount for the rest of that period. While
      the raise is in place, that limit's `auto_raise` field says when it
      expires.

      - `type: "auto_approval"`

        Always `auto_approval` for this variant.

        default: auto_approval

      - `amount: string`

        The per-user limit the approval set, as a non-negative integer decimal string in the minor unit of `currency`.

      - `currency: string`

        ISO 4217 code of the currency of `amount` and `increase_amount`.

      - `increase_amount: string`

        What the approval added to the limit that stopped the member, as a non-negative integer decimal string in the minor unit of `currency`.

  - `resolved_at: string or null`

    format: date-time

  - `resolved_by: BetaSpendLimitIncreaseRequestResolvedBy or null`

    Who approved or denied the increase request.

    - `BetaSpendLimitUserActor object`

      A user within the organization. `name` and `email_address` are
      null when the underlying account is unavailable or has been deleted;
      `deleted` is true only for deleted accounts.

    - `BetaSpendLimitScopedAPIKeyActor object`

      A scoped Admin API key acting on behalf of the organization.

  - `spend_summary: BetaSpendSummary or null`

    Per-member effective-limit report row (`GET /spend_limits/effective`).

    - `actor: BetaSpendLimitUserActor or BetaSpendLimitScopedAPIKeyActor`

      - `BetaSpendLimitUserActor object`

        A user within the organization. `name` and `email_address` are
        null when the underlying account is unavailable or has been deleted;
        `deleted` is true only for deleted accounts.

      - `BetaSpendLimitScopedAPIKeyActor object`

        A scoped Admin API key acting on behalf of the organization.

    - `amount: string or null`

      Effective limit amount as a non-negative integer decimal string in the minor unit of `currency` (cents for USD). `null` means no limit applies for this row's `period` — each period resolves independently, so another period may still cap this member.

    - `auto_raise: BetaSpendLimitAutoRaise or null`

      The `auto_raise` of the limit that `spend_limit_id` identifies: `null` unless `source` is the member's own per-user limit (type `user`) and that limit has an automatic raise.

      - `expires_at: string`

        RFC 3339 datetime at which the raise expires: the start of the limit's next period. The limit keeps the raised amount until Anthropic reverts it some time later, so this can be in the past.

        format: date-time

      - `reverts_to: BetaSpendLimitAutoRaiseRevertsTo`

        What the revert does: restore the member's earlier per-user amount, or remove this limit so an inherited one applies again.

        - `BetaSpendLimitAutoRaiseRevertsToAmount object`

          The member had a per-user limit before the raise. The revert restores
          this amount.

          - `type: "amount"`

            Always `amount` for this variant.

            default: amount

          - `amount: string`

            The per-user limit the member had before the raise, as a non-negative integer decimal string in the minor unit of the limit's `currency`.

        - `BetaSpendLimitAutoRaiseRevertsToInherited object`

          The member had no per-user limit for this period before the raise. The
          revert removes this limit, and any inherited limit applies again.

          - `type: "inherited"`

            Always `inherited` for this variant.

            default: inherited

      - `spend_limit_increase_request_id: string`

        Tagged ID (`slir_...`) of the spend-limit increase request whose automatic approval set this limit.

    - `currency: string`

      ISO 4217 code of the organization's billing currency; the unit for `amount` and `period_to_date_spend`.

    - `period: BetaSpendLimitPeriod`

      Period this row's effective limit and spend are reported for.

    - `period_to_date_spend: string`

      The member's spend so far in the current period, as a non-negative decimal string in the minor unit of `currency` (cents for USD). May carry fractional minor units up to three decimal places (e.g. `"12050.5"`) — metered usage is not rounded to whole cents. Reads as `"0"` when the spend reading is temporarily unavailable.

    - `scope: BetaSpendLimitUserScope or BetaSpendLimitSeatTierScope or BetaSpendLimitRBACGroupScope or 4 more`

      - `BetaSpendLimitUserScope object`

        Scope selecting a single member of the organization.

        - `type: "user"`

          Scope type. Always `user` for this scope.

          default: user

        - `user_id: string`

          Tagged ID of the member the spend limit applies to.

      - `BetaSpendLimitSeatTierScope object`

        - `type: "seat_tier"`

          default: seat_tier

        - `seat_tier: string`

      - `BetaSpendLimitRBACGroupScope object`

        - `type: "rbac_group"`

          default: rbac_group

        - `rbac_group_id: string`

      - `BetaSpendLimitOrganizationServiceScope object`

        - `type: "organization_service"`

          default: organization_service

        - `service: string`

      - `BetaSpendLimitOrganizationScope object`

        - `type: "organization"`

          default: organization

      - `BetaSpendLimitWorkspaceScope object`

        Scope selecting one workspace of a Claude Console organization.

        - `type: "workspace"`

          Scope type. Always `workspace` for this scope.

          default: workspace

        - `workspace_id: string`

          Tagged ID of the workspace the spend limit applies to.

      - `BetaSpendLimitUsageTierScope object`

        Scope of the monthly spend cap Anthropic sets for a Claude Console
        organization from its usage tier, or a higher cap Anthropic granted the
        organization. Read-only; its `created_at` and `updated_at` are the
        organization's creation time, so `amount` can change while `updated_at` stays
        the same.

        - `type: "usage_tier"`

          Scope type. Always `usage_tier` for this scope.

          default: usage_tier

    - `source: BetaSpendLimitUserScope or BetaSpendLimitSeatTierScope or BetaSpendLimitRBACGroupScope or 4 more`

      - `BetaSpendLimitUserScope object`

        Scope selecting a single member of the organization.

      - `BetaSpendLimitSeatTierScope object`

      - `BetaSpendLimitRBACGroupScope object`

      - `BetaSpendLimitOrganizationServiceScope object`

      - `BetaSpendLimitOrganizationScope object`

      - `BetaSpendLimitWorkspaceScope object`

        Scope selecting one workspace of a Claude Console organization.

      - `BetaSpendLimitUsageTierScope object`

        Scope of the monthly spend cap Anthropic sets for a Claude Console
        organization from its usage tier, or a higher cap Anthropic granted the
        organization. Read-only; its `created_at` and `updated_at` are the
        organization's creation time, so `amount` can change while `updated_at` stays
        the same.

    - `spend_limit_id: string`

  - `status: BetaSpendLimitIncreaseRequestStatus`

    - `"approved"`

    - `"denied"`

    - `"pending"`

- `next_page: string or null`

#### Example

```bash
curl https://api.anthropic.com/v1/organizations/spend_limit_increase_requests \
    -H 'anthropic-version: 2026-10-21' \
    -H "Authorization: Bearer $ANTHROPIC_API_KEY"
```

##### Response (200)

```json
{
  "data": [
    {
      "id": "id",
      "actor": {
        "deleted": true,
        "email_address": "email_address",
        "name": "name",
        "type": "user_actor",
        "user_id": "user_01WxYzAbCdEfGhJkMnPqRsTu"
      },
      "created_at": "2019-12-27T18:11:19.117Z",
      "period": "daily",
      "resolution": {
        "type": "decision"
      },
      "resolved_at": "2019-12-27T18:11:19.117Z",
      "resolved_by": {
        "deleted": true,
        "email_address": "email_address",
        "name": "name",
        "type": "user_actor",
        "user_id": "user_01WxYzAbCdEfGhJkMnPqRsTu"
      },
      "spend_summary": {
        "actor": {
          "deleted": true,
          "email_address": "email_address",
          "name": "name",
          "type": "user_actor",
          "user_id": "user_01WxYzAbCdEfGhJkMnPqRsTu"
        },
        "amount": "50000",
        "auto_raise": {
          "expires_at": "2019-12-27T18:11:19.117Z",
          "reverts_to": {
            "amount": "50000",
            "type": "amount"
          },
          "spend_limit_increase_request_id": "spend_limit_increase_request_id"
        },
        "currency": "USD",
        "period": "daily",
        "period_to_date_spend": "12050.5",
        "scope": {
          "type": "user",
          "user_id": "user_01WxYzAbCdEfGhJkMnPqRsTu"
        },
        "source": {
          "type": "user",
          "user_id": "user_01WxYzAbCdEfGhJkMnPqRsTu"
        },
        "spend_limit_id": "spend_limit_id"
      },
      "status": "approved",
      "type": "spend_limit_increase_request"
    }
  ],
  "next_page": "next_page"
}
```

### Get Spend Limit Increase Request

**GET** `/v1/organizations/spend_limit_increase_requests/{spend_limit_increase_request_id}`

Retrieve a spend limit increase request.

While `pending`, the response includes a live `spend_summary` for the
requester at the request's period.

#### Path parameters

- `spend_limit_increase_request_id: string`

  ID of the spend limit increase request.

#### Headers

- `"anthropic-version": optional string`

  The version of the Claude API you want to use.

  Read more about versioning and our version history [here](https://platform.claude.com/docs/en/api/versioning?sdk=http).

#### Returns

- `BetaSpendLimitIncreaseRequest object`

  - `type: "spend_limit_increase_request"`

    default: spend_limit_increase_request

  - `id: string`

  - `actor: BetaSpendLimitIncreaseRequestActor`

    Who submitted the increase request.

    - `BetaSpendLimitUserActor object`

      A user within the organization. `name` and `email_address` are
      null when the underlying account is unavailable or has been deleted;
      `deleted` is true only for deleted accounts.

      - `type: "user_actor"`

        Actor type. Always `user_actor`.

        default: user_actor

      - `deleted: boolean`

        True only when the underlying account has been deleted.

        default: false

      - `email_address: string or null`

        The user's email address. Null when the account is unavailable or has been deleted.

      - `name: string or null`

        The user's current display name. Null when the account is unavailable, has been deleted, or has no name set.

      - `user_id: string`

        Tagged ID of the user.

    - `BetaSpendLimitScopedAPIKeyActor object`

      A scoped Admin API key acting on behalf of the organization.

      - `type: "scoped_api_key_actor"`

        default: scoped_api_key_actor

      - `scoped_api_key_id: string`

  - `created_at: string`

    format: date-time

  - `period: BetaSpendLimitPeriod`

    - `"daily"`

    - `"monthly"`

    - `"weekly"`

  - `resolution: BetaSpendLimitIncreaseRequestResolution or null`

    How the request was resolved, or `null` while it is pending.

    - `BetaSpendLimitIncreaseRequestDecisionResolution object`

      The request was resolved in some way other than automatic approval: an
      approve or deny call to this API, an admin's action in claude.ai, or an
      action by Anthropic.

      - `type: "decision"`

        Always `decision` for this variant.

        default: decision

    - `BetaSpendLimitIncreaseRequestAutoApprovalResolution object`

      The request was approved automatically under the organization's
      auto-approval setting. The member's per-user limit for the request's
      `period` was raised by a fixed amount for the rest of that period. While
      the raise is in place, that limit's `auto_raise` field says when it
      expires.

      - `type: "auto_approval"`

        Always `auto_approval` for this variant.

        default: auto_approval

      - `amount: string`

        The per-user limit the approval set, as a non-negative integer decimal string in the minor unit of `currency`.

      - `currency: string`

        ISO 4217 code of the currency of `amount` and `increase_amount`.

      - `increase_amount: string`

        What the approval added to the limit that stopped the member, as a non-negative integer decimal string in the minor unit of `currency`.

  - `resolved_at: string or null`

    format: date-time

  - `resolved_by: BetaSpendLimitIncreaseRequestResolvedBy or null`

    Who approved or denied the increase request.

    - `BetaSpendLimitUserActor object`

      A user within the organization. `name` and `email_address` are
      null when the underlying account is unavailable or has been deleted;
      `deleted` is true only for deleted accounts.

    - `BetaSpendLimitScopedAPIKeyActor object`

      A scoped Admin API key acting on behalf of the organization.

  - `spend_summary: BetaSpendSummary or null`

    Per-member effective-limit report row (`GET /spend_limits/effective`).

    - `actor: BetaSpendLimitUserActor or BetaSpendLimitScopedAPIKeyActor`

      - `BetaSpendLimitUserActor object`

        A user within the organization. `name` and `email_address` are
        null when the underlying account is unavailable or has been deleted;
        `deleted` is true only for deleted accounts.

      - `BetaSpendLimitScopedAPIKeyActor object`

        A scoped Admin API key acting on behalf of the organization.

    - `amount: string or null`

      Effective limit amount as a non-negative integer decimal string in the minor unit of `currency` (cents for USD). `null` means no limit applies for this row's `period` — each period resolves independently, so another period may still cap this member.

    - `auto_raise: BetaSpendLimitAutoRaise or null`

      The `auto_raise` of the limit that `spend_limit_id` identifies: `null` unless `source` is the member's own per-user limit (type `user`) and that limit has an automatic raise.

      - `expires_at: string`

        RFC 3339 datetime at which the raise expires: the start of the limit's next period. The limit keeps the raised amount until Anthropic reverts it some time later, so this can be in the past.

        format: date-time

      - `reverts_to: BetaSpendLimitAutoRaiseRevertsTo`

        What the revert does: restore the member's earlier per-user amount, or remove this limit so an inherited one applies again.

        - `BetaSpendLimitAutoRaiseRevertsToAmount object`

          The member had a per-user limit before the raise. The revert restores
          this amount.

          - `type: "amount"`

            Always `amount` for this variant.

            default: amount

          - `amount: string`

            The per-user limit the member had before the raise, as a non-negative integer decimal string in the minor unit of the limit's `currency`.

        - `BetaSpendLimitAutoRaiseRevertsToInherited object`

          The member had no per-user limit for this period before the raise. The
          revert removes this limit, and any inherited limit applies again.

          - `type: "inherited"`

            Always `inherited` for this variant.

            default: inherited

      - `spend_limit_increase_request_id: string`

        Tagged ID (`slir_...`) of the spend-limit increase request whose automatic approval set this limit.

    - `currency: string`

      ISO 4217 code of the organization's billing currency; the unit for `amount` and `period_to_date_spend`.

    - `period: BetaSpendLimitPeriod`

      Period this row's effective limit and spend are reported for.

    - `period_to_date_spend: string`

      The member's spend so far in the current period, as a non-negative decimal string in the minor unit of `currency` (cents for USD). May carry fractional minor units up to three decimal places (e.g. `"12050.5"`) — metered usage is not rounded to whole cents. Reads as `"0"` when the spend reading is temporarily unavailable.

    - `scope: BetaSpendLimitUserScope or BetaSpendLimitSeatTierScope or BetaSpendLimitRBACGroupScope or 4 more`

      - `BetaSpendLimitUserScope object`

        Scope selecting a single member of the organization.

        - `type: "user"`

          Scope type. Always `user` for this scope.

          default: user

        - `user_id: string`

          Tagged ID of the member the spend limit applies to.

      - `BetaSpendLimitSeatTierScope object`

        - `type: "seat_tier"`

          default: seat_tier

        - `seat_tier: string`

      - `BetaSpendLimitRBACGroupScope object`

        - `type: "rbac_group"`

          default: rbac_group

        - `rbac_group_id: string`

      - `BetaSpendLimitOrganizationServiceScope object`

        - `type: "organization_service"`

          default: organization_service

        - `service: string`

      - `BetaSpendLimitOrganizationScope object`

        - `type: "organization"`

          default: organization

      - `BetaSpendLimitWorkspaceScope object`

        Scope selecting one workspace of a Claude Console organization.

        - `type: "workspace"`

          Scope type. Always `workspace` for this scope.

          default: workspace

        - `workspace_id: string`

          Tagged ID of the workspace the spend limit applies to.

      - `BetaSpendLimitUsageTierScope object`

        Scope of the monthly spend cap Anthropic sets for a Claude Console
        organization from its usage tier, or a higher cap Anthropic granted the
        organization. Read-only; its `created_at` and `updated_at` are the
        organization's creation time, so `amount` can change while `updated_at` stays
        the same.

        - `type: "usage_tier"`

          Scope type. Always `usage_tier` for this scope.

          default: usage_tier

    - `source: BetaSpendLimitUserScope or BetaSpendLimitSeatTierScope or BetaSpendLimitRBACGroupScope or 4 more`

      - `BetaSpendLimitUserScope object`

        Scope selecting a single member of the organization.

      - `BetaSpendLimitSeatTierScope object`

      - `BetaSpendLimitRBACGroupScope object`

      - `BetaSpendLimitOrganizationServiceScope object`

      - `BetaSpendLimitOrganizationScope object`

      - `BetaSpendLimitWorkspaceScope object`

        Scope selecting one workspace of a Claude Console organization.

      - `BetaSpendLimitUsageTierScope object`

        Scope of the monthly spend cap Anthropic sets for a Claude Console
        organization from its usage tier, or a higher cap Anthropic granted the
        organization. Read-only; its `created_at` and `updated_at` are the
        organization's creation time, so `amount` can change while `updated_at` stays
        the same.

    - `spend_limit_id: string`

  - `status: BetaSpendLimitIncreaseRequestStatus`

    - `"approved"`

    - `"denied"`

    - `"pending"`

#### Example

```bash
curl https://api.anthropic.com/v1/organizations/spend_limit_increase_requests/$SPEND_LIMIT_INCREASE_REQUEST_ID \
    -H 'anthropic-version: 2026-10-21' \
    -H "Authorization: Bearer $ANTHROPIC_API_KEY"
```

##### Response (200)

```json
{
  "id": "id",
  "actor": {
    "deleted": true,
    "email_address": "email_address",
    "name": "name",
    "type": "user_actor",
    "user_id": "user_01WxYzAbCdEfGhJkMnPqRsTu"
  },
  "created_at": "2019-12-27T18:11:19.117Z",
  "period": "daily",
  "resolution": {
    "type": "decision"
  },
  "resolved_at": "2019-12-27T18:11:19.117Z",
  "resolved_by": {
    "deleted": true,
    "email_address": "email_address",
    "name": "name",
    "type": "user_actor",
    "user_id": "user_01WxYzAbCdEfGhJkMnPqRsTu"
  },
  "spend_summary": {
    "actor": {
      "deleted": true,
      "email_address": "email_address",
      "name": "name",
      "type": "user_actor",
      "user_id": "user_01WxYzAbCdEfGhJkMnPqRsTu"
    },
    "amount": "50000",
    "auto_raise": {
      "expires_at": "2019-12-27T18:11:19.117Z",
      "reverts_to": {
        "amount": "50000",
        "type": "amount"
      },
      "spend_limit_increase_request_id": "spend_limit_increase_request_id"
    },
    "currency": "USD",
    "period": "daily",
    "period_to_date_spend": "12050.5",
    "scope": {
      "type": "user",
      "user_id": "user_01WxYzAbCdEfGhJkMnPqRsTu"
    },
    "source": {
      "type": "user",
      "user_id": "user_01WxYzAbCdEfGhJkMnPqRsTu"
    },
    "spend_limit_id": "spend_limit_id"
  },
  "status": "approved",
  "type": "spend_limit_increase_request"
}
```

### Approve Spend Limit Increase Request

**POST** `/v1/organizations/spend_limit_increase_requests/{spend_limit_increase_request_id}/approve`

Approve a pending spend limit increase request.

Writes a per-user spend limit at `amount` for the requester and
transitions the request to `approved`. `period` defaults to the period
the member was blocked on. Anthropic emails the requester unless
`suppress_notification` is set.

#### Path parameters

- `spend_limit_increase_request_id: string`

  ID of the spend limit increase request.

#### Headers

- `"anthropic-version": optional string`

  The version of the Claude API you want to use.

  Read more about versioning and our version history [here](https://platform.claude.com/docs/en/api/versioning?sdk=http).

#### Body parameters

- `amount: string`

  New per-user spend limit as a non-negative integer decimal string (minor units).

- `period: optional BetaSpendLimitPeriod or null`

  - `"daily"`

  - `"monthly"`

  - `"weekly"`

- `suppress_notification: optional boolean`

#### Returns

- `type: "spend_limit_increase_request"`

  default: spend_limit_increase_request

- `id: string`

- `actor: BetaSpendLimitIncreaseRequestActor`

  Who submitted the increase request.

  - `BetaSpendLimitUserActor object`

    A user within the organization. `name` and `email_address` are
    null when the underlying account is unavailable or has been deleted;
    `deleted` is true only for deleted accounts.

    - `type: "user_actor"`

      Actor type. Always `user_actor`.

      default: user_actor

    - `deleted: boolean`

      True only when the underlying account has been deleted.

      default: false

    - `email_address: string or null`

      The user's email address. Null when the account is unavailable or has been deleted.

    - `name: string or null`

      The user's current display name. Null when the account is unavailable, has been deleted, or has no name set.

    - `user_id: string`

      Tagged ID of the user.

  - `BetaSpendLimitScopedAPIKeyActor object`

    A scoped Admin API key acting on behalf of the organization.

    - `type: "scoped_api_key_actor"`

      default: scoped_api_key_actor

    - `scoped_api_key_id: string`

- `created_at: string`

  format: date-time

- `period: BetaSpendLimitPeriod`

  - `"daily"`

  - `"monthly"`

  - `"weekly"`

- `resolution: BetaSpendLimitIncreaseRequestResolution or null`

  How the request was resolved, or `null` while it is pending.

  - `BetaSpendLimitIncreaseRequestDecisionResolution object`

    The request was resolved in some way other than automatic approval: an
    approve or deny call to this API, an admin's action in claude.ai, or an
    action by Anthropic.

    - `type: "decision"`

      Always `decision` for this variant.

      default: decision

  - `BetaSpendLimitIncreaseRequestAutoApprovalResolution object`

    The request was approved automatically under the organization's
    auto-approval setting. The member's per-user limit for the request's
    `period` was raised by a fixed amount for the rest of that period. While
    the raise is in place, that limit's `auto_raise` field says when it
    expires.

    - `type: "auto_approval"`

      Always `auto_approval` for this variant.

      default: auto_approval

    - `amount: string`

      The per-user limit the approval set, as a non-negative integer decimal string in the minor unit of `currency`.

    - `currency: string`

      ISO 4217 code of the currency of `amount` and `increase_amount`.

    - `increase_amount: string`

      What the approval added to the limit that stopped the member, as a non-negative integer decimal string in the minor unit of `currency`.

- `resolved_at: string or null`

  format: date-time

- `resolved_by: BetaSpendLimitIncreaseRequestResolvedBy or null`

  Who approved or denied the increase request.

  - `BetaSpendLimitUserActor object`

    A user within the organization. `name` and `email_address` are
    null when the underlying account is unavailable or has been deleted;
    `deleted` is true only for deleted accounts.

  - `BetaSpendLimitScopedAPIKeyActor object`

    A scoped Admin API key acting on behalf of the organization.

- `spend_limit: BetaSpendLimit or null`

  A configured spend limit: a cap on metered spend for one scope and period.

  - `type: "spend_limit"`

    Object type. Always `spend_limit`.

    default: spend_limit

  - `id: string`

    Unique tagged ID of the spend limit (`spl_...`).

  - `amount: string or null`

    Limit amount as a non-negative integer decimal string in the minor unit of `currency` (cents for USD): "50000" is $500.00. `null` means no numeric cap is configured at this scope — see the effective report for whether a limit applies.

  - `auto_raise: BetaSpendLimitAutoRaise or null`

    Read-only. The automatic raise on this limit, or `null` if it has none. Only a Claude Enterprise member's per-user limit can have one. The raise is set when the member's spend-limit increase request is approved automatically, and Anthropic reverts the limit some time after the raise's `expires_at`. Setting the limit to a different amount before the revert, through this API or in claude.ai, ends the raise for good: this field becomes `null` and the limit is not reverted, even if a later write sets the raised amount again. Setting the same amount leaves the raise in place, and the limit still reverts. A later period's automatic approval can start a new raise on the same limit.

    - `expires_at: string`

      RFC 3339 datetime at which the raise expires: the start of the limit's next period. The limit keeps the raised amount until Anthropic reverts it some time later, so this can be in the past.

      format: date-time

    - `reverts_to: BetaSpendLimitAutoRaiseRevertsTo`

      What the revert does: restore the member's earlier per-user amount, or remove this limit so an inherited one applies again.

      - `BetaSpendLimitAutoRaiseRevertsToAmount object`

        The member had a per-user limit before the raise. The revert restores
        this amount.

        - `type: "amount"`

          Always `amount` for this variant.

          default: amount

        - `amount: string`

          The per-user limit the member had before the raise, as a non-negative integer decimal string in the minor unit of the limit's `currency`.

      - `BetaSpendLimitAutoRaiseRevertsToInherited object`

        The member had no per-user limit for this period before the raise. The
        revert removes this limit, and any inherited limit applies again.

        - `type: "inherited"`

          Always `inherited` for this variant.

          default: inherited

    - `spend_limit_increase_request_id: string`

      Tagged ID (`slir_...`) of the spend-limit increase request whose automatic approval set this limit.

  - `created_at: string`

    RFC 3339 datetime at which the spend limit was created.

    format: date-time

  - `currency: string`

    ISO 4217 code of the organization's billing currency; the unit for `amount`.

  - `is_enabled: boolean`

    Read-only. `false` when extra usage is switched off for this organization (`organization` limit); `amount` is kept and applies again when it's switched back on. Always `true` for other limits.

  - `period: BetaSpendLimitPeriod`

    Length of the window the limit resets over. `amount` caps spend within each period.

  - `scope: BetaSpendLimitUserScope or BetaSpendLimitSeatTierScope or BetaSpendLimitRBACGroupScope or 4 more`

    What the limit applies to. A tagged union on `type`; each variant carries the identifier for its scope.

    - `BetaSpendLimitUserScope object`

      Scope selecting a single member of the organization.

      - `type: "user"`

        Scope type. Always `user` for this scope.

        default: user

      - `user_id: string`

        Tagged ID of the member the spend limit applies to.

    - `BetaSpendLimitSeatTierScope object`

      - `type: "seat_tier"`

        default: seat_tier

      - `seat_tier: string`

    - `BetaSpendLimitRBACGroupScope object`

      - `type: "rbac_group"`

        default: rbac_group

      - `rbac_group_id: string`

    - `BetaSpendLimitOrganizationServiceScope object`

      - `type: "organization_service"`

        default: organization_service

      - `service: string`

    - `BetaSpendLimitOrganizationScope object`

      - `type: "organization"`

        default: organization

    - `BetaSpendLimitWorkspaceScope object`

      Scope selecting one workspace of a Claude Console organization.

      - `type: "workspace"`

        Scope type. Always `workspace` for this scope.

        default: workspace

      - `workspace_id: string`

        Tagged ID of the workspace the spend limit applies to.

    - `BetaSpendLimitUsageTierScope object`

      Scope of the monthly spend cap Anthropic sets for a Claude Console
      organization from its usage tier, or a higher cap Anthropic granted the
      organization. Read-only; its `created_at` and `updated_at` are the
      organization's creation time, so `amount` can change while `updated_at` stays
      the same.

      - `type: "usage_tier"`

        Scope type. Always `usage_tier` for this scope.

        default: usage_tier

  - `updated_at: string`

    RFC 3339 datetime at which the spend limit was last modified.

    format: date-time

- `spend_summary: BetaSpendSummary or null`

  Per-member effective-limit report row (`GET /spend_limits/effective`).

  - `actor: BetaSpendLimitUserActor or BetaSpendLimitScopedAPIKeyActor`

    - `BetaSpendLimitUserActor object`

      A user within the organization. `name` and `email_address` are
      null when the underlying account is unavailable or has been deleted;
      `deleted` is true only for deleted accounts.

    - `BetaSpendLimitScopedAPIKeyActor object`

      A scoped Admin API key acting on behalf of the organization.

  - `amount: string or null`

    Effective limit amount as a non-negative integer decimal string in the minor unit of `currency` (cents for USD). `null` means no limit applies for this row's `period` — each period resolves independently, so another period may still cap this member.

  - `auto_raise: BetaSpendLimitAutoRaise or null`

    The `auto_raise` of the limit that `spend_limit_id` identifies: `null` unless `source` is the member's own per-user limit (type `user`) and that limit has an automatic raise.

  - `currency: string`

    ISO 4217 code of the organization's billing currency; the unit for `amount` and `period_to_date_spend`.

  - `period: BetaSpendLimitPeriod`

    Period this row's effective limit and spend are reported for.

  - `period_to_date_spend: string`

    The member's spend so far in the current period, as a non-negative decimal string in the minor unit of `currency` (cents for USD). May carry fractional minor units up to three decimal places (e.g. `"12050.5"`) — metered usage is not rounded to whole cents. Reads as `"0"` when the spend reading is temporarily unavailable.

  - `scope: BetaSpendLimitUserScope or BetaSpendLimitSeatTierScope or BetaSpendLimitRBACGroupScope or 4 more`

    - `BetaSpendLimitUserScope object`

      Scope selecting a single member of the organization.

    - `BetaSpendLimitSeatTierScope object`

    - `BetaSpendLimitRBACGroupScope object`

    - `BetaSpendLimitOrganizationServiceScope object`

    - `BetaSpendLimitOrganizationScope object`

    - `BetaSpendLimitWorkspaceScope object`

      Scope selecting one workspace of a Claude Console organization.

    - `BetaSpendLimitUsageTierScope object`

      Scope of the monthly spend cap Anthropic sets for a Claude Console
      organization from its usage tier, or a higher cap Anthropic granted the
      organization. Read-only; its `created_at` and `updated_at` are the
      organization's creation time, so `amount` can change while `updated_at` stays
      the same.

  - `source: BetaSpendLimitUserScope or BetaSpendLimitSeatTierScope or BetaSpendLimitRBACGroupScope or 4 more`

    - `BetaSpendLimitUserScope object`

      Scope selecting a single member of the organization.

    - `BetaSpendLimitSeatTierScope object`

    - `BetaSpendLimitRBACGroupScope object`

    - `BetaSpendLimitOrganizationServiceScope object`

    - `BetaSpendLimitOrganizationScope object`

    - `BetaSpendLimitWorkspaceScope object`

      Scope selecting one workspace of a Claude Console organization.

    - `BetaSpendLimitUsageTierScope object`

      Scope of the monthly spend cap Anthropic sets for a Claude Console
      organization from its usage tier, or a higher cap Anthropic granted the
      organization. Read-only; its `created_at` and `updated_at` are the
      organization's creation time, so `amount` can change while `updated_at` stays
      the same.

  - `spend_limit_id: string`

- `status: BetaSpendLimitIncreaseRequestStatus`

  - `"approved"`

  - `"denied"`

  - `"pending"`

#### Errors

Any method can also return the general [HTTP errors](https://platform.claude.com/docs/en/api/errors?sdk=http).

Each code below is the value of `error.details.error_code` in the response body.

- `sandbox_egress_restricted` (HTTP status 403)

  The request came from a Claude sandbox with restricted network access, which is not allowed to make this request. Send it from outside the sandbox, or from a sandbox with unrestricted network access.

#### Example

```bash
curl https://api.anthropic.com/v1/organizations/spend_limit_increase_requests/$SPEND_LIMIT_INCREASE_REQUEST_ID/approve \
    -H 'Content-Type: application/json' \
    -H 'anthropic-version: 2026-10-21' \
    -H "Authorization: Bearer $ANTHROPIC_API_KEY" \
    -d '{
          "amount": "50000",
          "period": "monthly"
        }'
```

##### Response (200)

```json
{
  "id": "id",
  "actor": {
    "deleted": true,
    "email_address": "email_address",
    "name": "name",
    "type": "user_actor",
    "user_id": "user_01WxYzAbCdEfGhJkMnPqRsTu"
  },
  "created_at": "2019-12-27T18:11:19.117Z",
  "period": "daily",
  "resolution": {
    "type": "decision"
  },
  "resolved_at": "2019-12-27T18:11:19.117Z",
  "resolved_by": {
    "deleted": true,
    "email_address": "email_address",
    "name": "name",
    "type": "user_actor",
    "user_id": "user_01WxYzAbCdEfGhJkMnPqRsTu"
  },
  "spend_limit": {
    "id": "id",
    "amount": "50000",
    "auto_raise": {
      "expires_at": "2019-12-27T18:11:19.117Z",
      "reverts_to": {
        "amount": "50000",
        "type": "amount"
      },
      "spend_limit_increase_request_id": "spend_limit_increase_request_id"
    },
    "created_at": "2019-12-27T18:11:19.117Z",
    "currency": "USD",
    "is_enabled": true,
    "period": "daily",
    "scope": {
      "type": "user",
      "user_id": "user_01WxYzAbCdEfGhJkMnPqRsTu"
    },
    "type": "spend_limit",
    "updated_at": "2019-12-27T18:11:19.117Z"
  },
  "spend_summary": {
    "actor": {
      "deleted": true,
      "email_address": "email_address",
      "name": "name",
      "type": "user_actor",
      "user_id": "user_01WxYzAbCdEfGhJkMnPqRsTu"
    },
    "amount": "50000",
    "auto_raise": {
      "expires_at": "2019-12-27T18:11:19.117Z",
      "reverts_to": {
        "amount": "50000",
        "type": "amount"
      },
      "spend_limit_increase_request_id": "spend_limit_increase_request_id"
    },
    "currency": "USD",
    "period": "daily",
    "period_to_date_spend": "12050.5",
    "scope": {
      "type": "user",
      "user_id": "user_01WxYzAbCdEfGhJkMnPqRsTu"
    },
    "source": {
      "type": "user",
      "user_id": "user_01WxYzAbCdEfGhJkMnPqRsTu"
    },
    "spend_limit_id": "spend_limit_id"
  },
  "status": "approved",
  "type": "spend_limit_increase_request"
}
```

### Deny Spend Limit Increase Request

**POST** `/v1/organizations/spend_limit_increase_requests/{spend_limit_increase_request_id}/deny`

Deny a pending spend limit increase request.

Idempotent on `denied`; denying an already-`approved` request returns
400. Anthropic emails the requester unless `suppress_notification` is set.

#### Path parameters

- `spend_limit_increase_request_id: string`

  ID of the spend limit increase request.

#### Headers

- `"anthropic-version": optional string`

  The version of the Claude API you want to use.

  Read more about versioning and our version history [here](https://platform.claude.com/docs/en/api/versioning?sdk=http).

#### Body parameters

- `suppress_notification: optional boolean`

#### Returns

- `BetaSpendLimitIncreaseRequest object`

  - `type: "spend_limit_increase_request"`

    default: spend_limit_increase_request

  - `id: string`

  - `actor: BetaSpendLimitIncreaseRequestActor`

    Who submitted the increase request.

    - `BetaSpendLimitUserActor object`

      A user within the organization. `name` and `email_address` are
      null when the underlying account is unavailable or has been deleted;
      `deleted` is true only for deleted accounts.

      - `type: "user_actor"`

        Actor type. Always `user_actor`.

        default: user_actor

      - `deleted: boolean`

        True only when the underlying account has been deleted.

        default: false

      - `email_address: string or null`

        The user's email address. Null when the account is unavailable or has been deleted.

      - `name: string or null`

        The user's current display name. Null when the account is unavailable, has been deleted, or has no name set.

      - `user_id: string`

        Tagged ID of the user.

    - `BetaSpendLimitScopedAPIKeyActor object`

      A scoped Admin API key acting on behalf of the organization.

      - `type: "scoped_api_key_actor"`

        default: scoped_api_key_actor

      - `scoped_api_key_id: string`

  - `created_at: string`

    format: date-time

  - `period: BetaSpendLimitPeriod`

    - `"daily"`

    - `"monthly"`

    - `"weekly"`

  - `resolution: BetaSpendLimitIncreaseRequestResolution or null`

    How the request was resolved, or `null` while it is pending.

    - `BetaSpendLimitIncreaseRequestDecisionResolution object`

      The request was resolved in some way other than automatic approval: an
      approve or deny call to this API, an admin's action in claude.ai, or an
      action by Anthropic.

      - `type: "decision"`

        Always `decision` for this variant.

        default: decision

    - `BetaSpendLimitIncreaseRequestAutoApprovalResolution object`

      The request was approved automatically under the organization's
      auto-approval setting. The member's per-user limit for the request's
      `period` was raised by a fixed amount for the rest of that period. While
      the raise is in place, that limit's `auto_raise` field says when it
      expires.

      - `type: "auto_approval"`

        Always `auto_approval` for this variant.

        default: auto_approval

      - `amount: string`

        The per-user limit the approval set, as a non-negative integer decimal string in the minor unit of `currency`.

      - `currency: string`

        ISO 4217 code of the currency of `amount` and `increase_amount`.

      - `increase_amount: string`

        What the approval added to the limit that stopped the member, as a non-negative integer decimal string in the minor unit of `currency`.

  - `resolved_at: string or null`

    format: date-time

  - `resolved_by: BetaSpendLimitIncreaseRequestResolvedBy or null`

    Who approved or denied the increase request.

    - `BetaSpendLimitUserActor object`

      A user within the organization. `name` and `email_address` are
      null when the underlying account is unavailable or has been deleted;
      `deleted` is true only for deleted accounts.

    - `BetaSpendLimitScopedAPIKeyActor object`

      A scoped Admin API key acting on behalf of the organization.

  - `spend_summary: BetaSpendSummary or null`

    Per-member effective-limit report row (`GET /spend_limits/effective`).

    - `actor: BetaSpendLimitUserActor or BetaSpendLimitScopedAPIKeyActor`

      - `BetaSpendLimitUserActor object`

        A user within the organization. `name` and `email_address` are
        null when the underlying account is unavailable or has been deleted;
        `deleted` is true only for deleted accounts.

      - `BetaSpendLimitScopedAPIKeyActor object`

        A scoped Admin API key acting on behalf of the organization.

    - `amount: string or null`

      Effective limit amount as a non-negative integer decimal string in the minor unit of `currency` (cents for USD). `null` means no limit applies for this row's `period` — each period resolves independently, so another period may still cap this member.

    - `auto_raise: BetaSpendLimitAutoRaise or null`

      The `auto_raise` of the limit that `spend_limit_id` identifies: `null` unless `source` is the member's own per-user limit (type `user`) and that limit has an automatic raise.

      - `expires_at: string`

        RFC 3339 datetime at which the raise expires: the start of the limit's next period. The limit keeps the raised amount until Anthropic reverts it some time later, so this can be in the past.

        format: date-time

      - `reverts_to: BetaSpendLimitAutoRaiseRevertsTo`

        What the revert does: restore the member's earlier per-user amount, or remove this limit so an inherited one applies again.

        - `BetaSpendLimitAutoRaiseRevertsToAmount object`

          The member had a per-user limit before the raise. The revert restores
          this amount.

          - `type: "amount"`

            Always `amount` for this variant.

            default: amount

          - `amount: string`

            The per-user limit the member had before the raise, as a non-negative integer decimal string in the minor unit of the limit's `currency`.

        - `BetaSpendLimitAutoRaiseRevertsToInherited object`

          The member had no per-user limit for this period before the raise. The
          revert removes this limit, and any inherited limit applies again.

          - `type: "inherited"`

            Always `inherited` for this variant.

            default: inherited

      - `spend_limit_increase_request_id: string`

        Tagged ID (`slir_...`) of the spend-limit increase request whose automatic approval set this limit.

    - `currency: string`

      ISO 4217 code of the organization's billing currency; the unit for `amount` and `period_to_date_spend`.

    - `period: BetaSpendLimitPeriod`

      Period this row's effective limit and spend are reported for.

    - `period_to_date_spend: string`

      The member's spend so far in the current period, as a non-negative decimal string in the minor unit of `currency` (cents for USD). May carry fractional minor units up to three decimal places (e.g. `"12050.5"`) — metered usage is not rounded to whole cents. Reads as `"0"` when the spend reading is temporarily unavailable.

    - `scope: BetaSpendLimitUserScope or BetaSpendLimitSeatTierScope or BetaSpendLimitRBACGroupScope or 4 more`

      - `BetaSpendLimitUserScope object`

        Scope selecting a single member of the organization.

        - `type: "user"`

          Scope type. Always `user` for this scope.

          default: user

        - `user_id: string`

          Tagged ID of the member the spend limit applies to.

      - `BetaSpendLimitSeatTierScope object`

        - `type: "seat_tier"`

          default: seat_tier

        - `seat_tier: string`

      - `BetaSpendLimitRBACGroupScope object`

        - `type: "rbac_group"`

          default: rbac_group

        - `rbac_group_id: string`

      - `BetaSpendLimitOrganizationServiceScope object`

        - `type: "organization_service"`

          default: organization_service

        - `service: string`

      - `BetaSpendLimitOrganizationScope object`

        - `type: "organization"`

          default: organization

      - `BetaSpendLimitWorkspaceScope object`

        Scope selecting one workspace of a Claude Console organization.

        - `type: "workspace"`

          Scope type. Always `workspace` for this scope.

          default: workspace

        - `workspace_id: string`

          Tagged ID of the workspace the spend limit applies to.

      - `BetaSpendLimitUsageTierScope object`

        Scope of the monthly spend cap Anthropic sets for a Claude Console
        organization from its usage tier, or a higher cap Anthropic granted the
        organization. Read-only; its `created_at` and `updated_at` are the
        organization's creation time, so `amount` can change while `updated_at` stays
        the same.

        - `type: "usage_tier"`

          Scope type. Always `usage_tier` for this scope.

          default: usage_tier

    - `source: BetaSpendLimitUserScope or BetaSpendLimitSeatTierScope or BetaSpendLimitRBACGroupScope or 4 more`

      - `BetaSpendLimitUserScope object`

        Scope selecting a single member of the organization.

      - `BetaSpendLimitSeatTierScope object`

      - `BetaSpendLimitRBACGroupScope object`

      - `BetaSpendLimitOrganizationServiceScope object`

      - `BetaSpendLimitOrganizationScope object`

      - `BetaSpendLimitWorkspaceScope object`

        Scope selecting one workspace of a Claude Console organization.

      - `BetaSpendLimitUsageTierScope object`

        Scope of the monthly spend cap Anthropic sets for a Claude Console
        organization from its usage tier, or a higher cap Anthropic granted the
        organization. Read-only; its `created_at` and `updated_at` are the
        organization's creation time, so `amount` can change while `updated_at` stays
        the same.

    - `spend_limit_id: string`

  - `status: BetaSpendLimitIncreaseRequestStatus`

    - `"approved"`

    - `"denied"`

    - `"pending"`

#### Errors

Any method can also return the general [HTTP errors](https://platform.claude.com/docs/en/api/errors?sdk=http).

Each code below is the value of `error.details.error_code` in the response body.

- `sandbox_egress_restricted` (HTTP status 403)

  The request came from a Claude sandbox with restricted network access, which is not allowed to make this request. Send it from outside the sandbox, or from a sandbox with unrestricted network access.

#### Example

```bash
curl https://api.anthropic.com/v1/organizations/spend_limit_increase_requests/$SPEND_LIMIT_INCREASE_REQUEST_ID/deny \
    -H 'Content-Type: application/json' \
    -H 'anthropic-version: 2026-10-21' \
    -H "Authorization: Bearer $ANTHROPIC_API_KEY" \
    -d '{}'
```

##### Response (200)

```json
{
  "id": "id",
  "actor": {
    "deleted": true,
    "email_address": "email_address",
    "name": "name",
    "type": "user_actor",
    "user_id": "user_01WxYzAbCdEfGhJkMnPqRsTu"
  },
  "created_at": "2019-12-27T18:11:19.117Z",
  "period": "daily",
  "resolution": {
    "type": "decision"
  },
  "resolved_at": "2019-12-27T18:11:19.117Z",
  "resolved_by": {
    "deleted": true,
    "email_address": "email_address",
    "name": "name",
    "type": "user_actor",
    "user_id": "user_01WxYzAbCdEfGhJkMnPqRsTu"
  },
  "spend_summary": {
    "actor": {
      "deleted": true,
      "email_address": "email_address",
      "name": "name",
      "type": "user_actor",
      "user_id": "user_01WxYzAbCdEfGhJkMnPqRsTu"
    },
    "amount": "50000",
    "auto_raise": {
      "expires_at": "2019-12-27T18:11:19.117Z",
      "reverts_to": {
        "amount": "50000",
        "type": "amount"
      },
      "spend_limit_increase_request_id": "spend_limit_increase_request_id"
    },
    "currency": "USD",
    "period": "daily",
    "period_to_date_spend": "12050.5",
    "scope": {
      "type": "user",
      "user_id": "user_01WxYzAbCdEfGhJkMnPqRsTu"
    },
    "source": {
      "type": "user",
      "user_id": "user_01WxYzAbCdEfGhJkMnPqRsTu"
    },
    "spend_limit_id": "spend_limit_id"
  },
  "status": "approved",
  "type": "spend_limit_increase_request"
}
```

## Organization › RBAC Groups

### Create RBAC Group

**POST** `/v1/organizations/rbac_groups`

Create an RBAC Group in the Claude Enterprise tenant. Groups created via the API have source type `"direct"`.

The RBAC Groups API is available to Claude Enterprise organizations only.

#### Headers

- `"anthropic-version": optional string`

  The version of the Claude API you want to use.

  Read more about versioning and our version history [here](https://platform.claude.com/docs/en/api/versioning?sdk=http).

#### Body parameters

- `name: string`

  Name of the RBAC Group. Not uniqueness-enforced.

  minLength: 1, maxLength: 255

#### Returns

- `BetaRBACGroup object`

  - `type: "rbac_group"`

    Object type.

    For RBAC Groups, this is always `"rbac_group"`.

    default: rbac_group

  - `id: string`

    ID of the RBAC Group.

  - `created_at: string`

    RFC 3339 timestamp of when the RBAC Group was created.

    format: date-time

  - `name: string`

    Name of the RBAC Group. Not uniqueness-enforced.

  - `role_ids: array of string or null`

    RBAC Role IDs attached to this RBAC Group. Role attachment is managed in the admin settings and is read-only on this API. `null` means role data was temporarily unavailable — retry to distinguish from an empty list.

  - `source_type: "direct" or "scim"`

    How the RBAC Group was created: `"direct"` for groups created directly (for example, in the organization's admin settings), `"scim"` for groups provisioned by the identity provider.

    - `"direct"`

    - `"scim"`

  - `updated_at: string`

    RFC 3339 timestamp of when the RBAC Group was last updated.

    format: date-time

#### Errors

Any method can also return the general [HTTP errors](https://platform.claude.com/docs/en/api/errors?sdk=http).

Each code below is the value of `error.details.error_code` in the response body.

- `sandbox_egress_restricted` (HTTP status 403)

  The request came from a Claude sandbox with restricted network access, which is not allowed to make this request. Send it from outside the sandbox, or from a sandbox with unrestricted network access.

#### Example

```bash
curl https://api.anthropic.com/v1/organizations/rbac_groups \
    -H 'Content-Type: application/json' \
    -H 'anthropic-version: 2026-10-21' \
    -H "Authorization: Bearer $ANTHROPIC_API_KEY" \
    -d '{
          "name": "Engineering"
        }'
```

##### Response (200)

```json
{
  "id": "rbac_group_012rppKaSVsmTo6NqRDXQXNF",
  "created_at": "2024-10-30T23:58:27.427722Z",
  "name": "Engineering",
  "role_ids": [
    "rbac_role_016J8xVtKpDq3Wy9ZmN2hR4s"
  ],
  "source_type": "direct",
  "type": "rbac_group",
  "updated_at": "2024-10-30T23:58:27.427722Z"
}
```

### List RBAC Groups

**GET** `/v1/organizations/rbac_groups`

List RBAC Groups in the Claude Enterprise tenant.

The RBAC Groups API is available to Claude Enterprise organizations only.

#### Query parameters

- `limit: optional number`

  Number of items to return per page.

  Defaults to `20`. Ranges from `1` to `1000`.

  default: 20, minimum: 1, maximum: 1000

- `page: optional string`

  Optionally set to the `next_page` token from the previous response.

#### Headers

- `"anthropic-version": optional string`

  The version of the Claude API you want to use.

  Read more about versioning and our version history [here](https://platform.claude.com/docs/en/api/versioning?sdk=http).

#### Returns

- `data: array of BetaRBACGroup`

  - `type: "rbac_group"`

    Object type.

    For RBAC Groups, this is always `"rbac_group"`.

    default: rbac_group

  - `id: string`

    ID of the RBAC Group.

  - `created_at: string`

    RFC 3339 timestamp of when the RBAC Group was created.

    format: date-time

  - `name: string`

    Name of the RBAC Group. Not uniqueness-enforced.

  - `role_ids: array of string or null`

    RBAC Role IDs attached to this RBAC Group. Role attachment is managed in the admin settings and is read-only on this API. `null` means role data was temporarily unavailable — retry to distinguish from an empty list.

  - `source_type: "direct" or "scim"`

    How the RBAC Group was created: `"direct"` for groups created directly (for example, in the organization's admin settings), `"scim"` for groups provisioned by the identity provider.

    - `"direct"`

    - `"scim"`

  - `updated_at: string`

    RFC 3339 timestamp of when the RBAC Group was last updated.

    format: date-time

- `has_more: boolean`

  Indicates if there are more results in the requested page direction.

- `next_page: string or null`

  Token to provide in as `page` in the subsequent request to retrieve the next page of data.

#### Example

```bash
curl https://api.anthropic.com/v1/organizations/rbac_groups \
    -H 'anthropic-version: 2026-10-21' \
    -H "Authorization: Bearer $ANTHROPIC_API_KEY"
```

##### Response (200)

```json
{
  "data": [
    {
      "id": "rbac_group_012rppKaSVsmTo6NqRDXQXNF",
      "created_at": "2024-10-30T23:58:27.427722Z",
      "name": "Engineering",
      "role_ids": [
        "rbac_role_016J8xVtKpDq3Wy9ZmN2hR4s"
      ],
      "source_type": "direct",
      "type": "rbac_group",
      "updated_at": "2024-10-30T23:58:27.427722Z"
    }
  ],
  "has_more": false,
  "next_page": "eyJjdXJzb3IiOiAicmJhY19ncm91cF8wMSJ9"
}
```

### Get RBAC Group

**GET** `/v1/organizations/rbac_groups/{rbac_group_id}`

Retrieve an RBAC Group by ID.

The RBAC Groups API is available to Claude Enterprise organizations only.

#### Path parameters

- `rbac_group_id: string`

  ID of the RBAC Group.

#### Headers

- `"anthropic-version": optional string`

  The version of the Claude API you want to use.

  Read more about versioning and our version history [here](https://platform.claude.com/docs/en/api/versioning?sdk=http).

#### Returns

- `BetaRBACGroup object`

  - `type: "rbac_group"`

    Object type.

    For RBAC Groups, this is always `"rbac_group"`.

    default: rbac_group

  - `id: string`

    ID of the RBAC Group.

  - `created_at: string`

    RFC 3339 timestamp of when the RBAC Group was created.

    format: date-time

  - `name: string`

    Name of the RBAC Group. Not uniqueness-enforced.

  - `role_ids: array of string or null`

    RBAC Role IDs attached to this RBAC Group. Role attachment is managed in the admin settings and is read-only on this API. `null` means role data was temporarily unavailable — retry to distinguish from an empty list.

  - `source_type: "direct" or "scim"`

    How the RBAC Group was created: `"direct"` for groups created directly (for example, in the organization's admin settings), `"scim"` for groups provisioned by the identity provider.

    - `"direct"`

    - `"scim"`

  - `updated_at: string`

    RFC 3339 timestamp of when the RBAC Group was last updated.

    format: date-time

#### Example

```bash
curl https://api.anthropic.com/v1/organizations/rbac_groups/$RBAC_GROUP_ID \
    -H 'anthropic-version: 2026-10-21' \
    -H "Authorization: Bearer $ANTHROPIC_API_KEY"
```

##### Response (200)

```json
{
  "id": "rbac_group_012rppKaSVsmTo6NqRDXQXNF",
  "created_at": "2024-10-30T23:58:27.427722Z",
  "name": "Engineering",
  "role_ids": [
    "rbac_role_016J8xVtKpDq3Wy9ZmN2hR4s"
  ],
  "source_type": "direct",
  "type": "rbac_group",
  "updated_at": "2024-10-30T23:58:27.427722Z"
}
```

### Update RBAC Group

**POST** `/v1/organizations/rbac_groups/{rbac_group_id}`

Update an RBAC Group's name. Groups provisioned by an identity provider (source type `"scim"`) cannot be modified via the API.

The RBAC Groups API is available to Claude Enterprise organizations only.

#### Path parameters

- `rbac_group_id: string`

  ID of the RBAC Group.

#### Headers

- `"anthropic-version": optional string`

  The version of the Claude API you want to use.

  Read more about versioning and our version history [here](https://platform.claude.com/docs/en/api/versioning?sdk=http).

#### Body parameters

- `name: optional string or null`

  Name of the RBAC Group. Not uniqueness-enforced.

  minLength: 1, maxLength: 255

#### Returns

- `BetaRBACGroup object`

  - `type: "rbac_group"`

    Object type.

    For RBAC Groups, this is always `"rbac_group"`.

    default: rbac_group

  - `id: string`

    ID of the RBAC Group.

  - `created_at: string`

    RFC 3339 timestamp of when the RBAC Group was created.

    format: date-time

  - `name: string`

    Name of the RBAC Group. Not uniqueness-enforced.

  - `role_ids: array of string or null`

    RBAC Role IDs attached to this RBAC Group. Role attachment is managed in the admin settings and is read-only on this API. `null` means role data was temporarily unavailable — retry to distinguish from an empty list.

  - `source_type: "direct" or "scim"`

    How the RBAC Group was created: `"direct"` for groups created directly (for example, in the organization's admin settings), `"scim"` for groups provisioned by the identity provider.

    - `"direct"`

    - `"scim"`

  - `updated_at: string`

    RFC 3339 timestamp of when the RBAC Group was last updated.

    format: date-time

#### Errors

Any method can also return the general [HTTP errors](https://platform.claude.com/docs/en/api/errors?sdk=http).

Each code below is the value of `error.details.error_code` in the response body.

- `sandbox_egress_restricted` (HTTP status 403)

  The request came from a Claude sandbox with restricted network access, which is not allowed to make this request. Send it from outside the sandbox, or from a sandbox with unrestricted network access.

#### Example

```bash
curl https://api.anthropic.com/v1/organizations/rbac_groups/$RBAC_GROUP_ID \
    -H 'Content-Type: application/json' \
    -H 'anthropic-version: 2026-10-21' \
    -H "Authorization: Bearer $ANTHROPIC_API_KEY" \
    -d '{
          "name": "Engineering"
        }'
```

##### Response (200)

```json
{
  "id": "rbac_group_012rppKaSVsmTo6NqRDXQXNF",
  "created_at": "2024-10-30T23:58:27.427722Z",
  "name": "Engineering",
  "role_ids": [
    "rbac_role_016J8xVtKpDq3Wy9ZmN2hR4s"
  ],
  "source_type": "direct",
  "type": "rbac_group",
  "updated_at": "2024-10-30T23:58:27.427722Z"
}
```

### Delete RBAC Group

**DELETE** `/v1/organizations/rbac_groups/{rbac_group_id}`

Delete an RBAC Group. Groups provisioned by an identity provider (source type `"scim"`) cannot be deleted via the API while a directory is connected.

The RBAC Groups API is available to Claude Enterprise organizations only.

#### Path parameters

- `rbac_group_id: string`

  ID of the RBAC Group.

#### Headers

- `"anthropic-version": optional string`

  The version of the Claude API you want to use.

  Read more about versioning and our version history [here](https://platform.claude.com/docs/en/api/versioning?sdk=http).

#### Returns

- `BetaDeletedRBACGroup object`

  - `type: "rbac_group_deleted"`

    Deleted object type.

    For RBAC Groups, this is always `"rbac_group_deleted"`.

    default: rbac_group_deleted

  - `rbac_group_id: string`

    ID of the RBAC Group.

  - `id: string`

    **Deprecated**: Use `rbac_group_id` instead; `id` always has the same value.

    ID of the RBAC Group.

#### Errors

Any method can also return the general [HTTP errors](https://platform.claude.com/docs/en/api/errors?sdk=http).

Each code below is the value of `error.details.error_code` in the response body.

- `rbac_group_grants_owner_access` (HTTP status 400)

  A role attached to an RBAC Group in the request grants owner access, so this API does not add members to that group (directly or through an invite), remove its members, or delete it. Make the change in the organization's admin settings in Claude.

- `rbac_group_owner_access_unconfirmed` (HTTP status 400)

  The API could not finish checking whether an RBAC Group in the request grants owner access, so it made no change. Retrying the same request will not help. Make the change in the organization's admin settings in Claude.

- `sandbox_egress_restricted` (HTTP status 403)

  The request came from a Claude sandbox with restricted network access, which is not allowed to make this request. Send it from outside the sandbox, or from a sandbox with unrestricted network access.

#### Example

```bash
curl https://api.anthropic.com/v1/organizations/rbac_groups/$RBAC_GROUP_ID \
    -X DELETE \
    -H 'anthropic-version: 2026-10-21' \
    -H "Authorization: Bearer $ANTHROPIC_API_KEY"
```

##### Response (200)

```json
{
  "id": "rbac_group_012rppKaSVsmTo6NqRDXQXNF",
  "rbac_group_id": "rbac_group_012rppKaSVsmTo6NqRDXQXNF",
  "type": "rbac_group_deleted"
}
```

## Organization › RBAC Groups › Members

### List RBAC Group Members

**GET** `/v1/organizations/rbac_groups/{rbac_group_id}/members`

List members of an RBAC Group.

The RBAC Groups API is available to Claude Enterprise organizations only.

#### Path parameters

- `rbac_group_id: string`

  ID of the RBAC Group.

#### Query parameters

- `limit: optional number`

  Number of items to return per page.

  Defaults to `20`. Ranges from `1` to `1000`.

  default: 20, minimum: 1, maximum: 1000

- `page: optional string`

  Optionally set to the `next_page` token from the previous response.

#### Headers

- `"anthropic-version": optional string`

  The version of the Claude API you want to use.

  Read more about versioning and our version history [here](https://platform.claude.com/docs/en/api/versioning?sdk=http).

#### Returns

- `data: array of BetaRBACGroupMember`

  - `type: "rbac_group_member"`

    Object type.

    For RBAC Group Members, this is always `"rbac_group_member"`.

    default: rbac_group_member

  - `created_at: string`

    RFC 3339 timestamp of when the User was added to the RBAC Group.

    format: date-time

  - `email: string`

    Email of the User.

  - `rbac_group_id: string`

    ID of the RBAC Group.

  - `user_id: string`

    ID of the User.

- `has_more: boolean`

  Indicates if there are more results in the requested page direction.

- `next_page: string or null`

  Token to provide in as `page` in the subsequent request to retrieve the next page of data.

#### Example

```bash
curl https://api.anthropic.com/v1/organizations/rbac_groups/$RBAC_GROUP_ID/members \
    -H 'anthropic-version: 2026-10-21' \
    -H "Authorization: Bearer $ANTHROPIC_API_KEY"
```

##### Response (200)

```json
{
  "data": [
    {
      "created_at": "2024-10-30T23:58:27.427722Z",
      "email": "user@example.com",
      "rbac_group_id": "rbac_group_012rppKaSVsmTo6NqRDXQXNF",
      "type": "rbac_group_member",
      "user_id": "user_01WxYzAbCdEfGhJkMnPqRsTu"
    }
  ],
  "has_more": false,
  "next_page": "eyJjdXJzb3IiOiAicmJhY19ncm91cF8wMSJ9"
}
```

### Add RBAC Group Member

**POST** `/v1/organizations/rbac_groups/{rbac_group_id}/members`

Add a User to an RBAC Group. Membership of groups provisioned by an identity provider (source type `"scim"`) cannot be modified via the API.

The RBAC Groups API is available to Claude Enterprise organizations only.

#### Path parameters

- `rbac_group_id: string`

  ID of the RBAC Group.

#### Headers

- `"anthropic-version": optional string`

  The version of the Claude API you want to use.

  Read more about versioning and our version history [here](https://platform.claude.com/docs/en/api/versioning?sdk=http).

#### Body parameters

- `user_id: string`

  ID of the User.

#### Returns

- `BetaRBACGroupMember object`

  - `type: "rbac_group_member"`

    Object type.

    For RBAC Group Members, this is always `"rbac_group_member"`.

    default: rbac_group_member

  - `created_at: string`

    RFC 3339 timestamp of when the User was added to the RBAC Group.

    format: date-time

  - `email: string`

    Email of the User.

  - `rbac_group_id: string`

    ID of the RBAC Group.

  - `user_id: string`

    ID of the User.

#### Errors

Any method can also return the general [HTTP errors](https://platform.claude.com/docs/en/api/errors?sdk=http).

Each code below is the value of `error.details.error_code` in the response body.

- `rbac_group_grants_owner_access` (HTTP status 400)

  A role attached to an RBAC Group in the request grants owner access, so this API does not add members to that group (directly or through an invite), remove its members, or delete it. Make the change in the organization's admin settings in Claude.

- `rbac_group_owner_access_unconfirmed` (HTTP status 400)

  The API could not finish checking whether an RBAC Group in the request grants owner access, so it made no change. Retrying the same request will not help. Make the change in the organization's admin settings in Claude.

- `sandbox_egress_restricted` (HTTP status 403)

  The request came from a Claude sandbox with restricted network access, which is not allowed to make this request. Send it from outside the sandbox, or from a sandbox with unrestricted network access.

#### Example

```bash
curl https://api.anthropic.com/v1/organizations/rbac_groups/$RBAC_GROUP_ID/members \
    -H 'Content-Type: application/json' \
    -H 'anthropic-version: 2026-10-21' \
    -H "Authorization: Bearer $ANTHROPIC_API_KEY" \
    -d '{
          "user_id": "user_01WxYzAbCdEfGhJkMnPqRsTu"
        }'
```

##### Response (200)

```json
{
  "created_at": "2024-10-30T23:58:27.427722Z",
  "email": "user@example.com",
  "rbac_group_id": "rbac_group_012rppKaSVsmTo6NqRDXQXNF",
  "type": "rbac_group_member",
  "user_id": "user_01WxYzAbCdEfGhJkMnPqRsTu"
}
```

### Remove RBAC Group Member

**DELETE** `/v1/organizations/rbac_groups/{rbac_group_id}/members/{user_id}`

Remove a User from an RBAC Group. Membership of groups provisioned by an identity provider (source type `"scim"`) cannot be modified via the API.

The RBAC Groups API is available to Claude Enterprise organizations only.

#### Path parameters

- `rbac_group_id: string`

  ID of the RBAC Group.

- `user_id: string`

  ID of the User.

#### Headers

- `"anthropic-version": optional string`

  The version of the Claude API you want to use.

  Read more about versioning and our version history [here](https://platform.claude.com/docs/en/api/versioning?sdk=http).

#### Returns

- `BetaDeletedRBACGroupMember object`

  - `type: "rbac_group_member_deleted"`

    Deleted object type. For RBAC Group Members, this is always `"rbac_group_member_deleted"`.

    default: rbac_group_member_deleted

  - `rbac_group_id: string`

    ID of the RBAC Group.

  - `user_id: string`

    ID of the User.

#### Errors

Any method can also return the general [HTTP errors](https://platform.claude.com/docs/en/api/errors?sdk=http).

Each code below is the value of `error.details.error_code` in the response body.

- `rbac_group_grants_owner_access` (HTTP status 400)

  A role attached to an RBAC Group in the request grants owner access, so this API does not add members to that group (directly or through an invite), remove its members, or delete it. Make the change in the organization's admin settings in Claude.

- `rbac_group_owner_access_unconfirmed` (HTTP status 400)

  The API could not finish checking whether an RBAC Group in the request grants owner access, so it made no change. Retrying the same request will not help. Make the change in the organization's admin settings in Claude.

- `sandbox_egress_restricted` (HTTP status 403)

  The request came from a Claude sandbox with restricted network access, which is not allowed to make this request. Send it from outside the sandbox, or from a sandbox with unrestricted network access.

#### Example

```bash
curl https://api.anthropic.com/v1/organizations/rbac_groups/$RBAC_GROUP_ID/members/$USER_ID \
    -X DELETE \
    -H 'anthropic-version: 2026-10-21' \
    -H "Authorization: Bearer $ANTHROPIC_API_KEY"
```

##### Response (200)

```json
{
  "rbac_group_id": "rbac_group_012rppKaSVsmTo6NqRDXQXNF",
  "type": "rbac_group_member_deleted",
  "user_id": "user_01WxYzAbCdEfGhJkMnPqRsTu"
}
```

## Organization › RBAC Roles

### List RBAC Roles

**GET** `/v1/organizations/rbac_roles`

List RBAC Roles in the organization.

The RBAC Roles API is available to Claude Enterprise organizations only.

#### Query parameters

- `limit: optional number`

  Number of items to return per page.

  Defaults to `20`. Ranges from `1` to `1000`.

  default: 20, minimum: 1, maximum: 1000

- `page: optional string`

  Optionally set to the `next_page` token from the previous response.

#### Headers

- `"anthropic-version": optional string`

  The version of the Claude API you want to use.

  Read more about versioning and our version history [here](https://platform.claude.com/docs/en/api/versioning?sdk=http).

#### Returns

- `data: array of BetaRBACRole`

  - `type: "rbac_role"`

    Object type.

    For RBAC Roles, this is always `"rbac_role"`.

    default: rbac_role

  - `id: string`

    ID of the RBAC Role.

  - `created_at: string`

    RFC 3339 datetime string indicating when the RBAC Role was created.

    format: date-time

  - `display_name: string`

    Name of the RBAC Role. For a built-in role, this is Anthropic's name for the access that the role grants. Anthropic may change this name, so to keep a lasting reference to a role, store its `id`.

  - `source: BetaRBACRoleSource`

    Whether the RBAC Role is built-in or custom. More values of `type` may be added, so do not treat every role that is not `built_in` as `custom`.

    - `BetaRBACRoleSourceBuiltIn object`

      - `type: "built_in"`

        Anthropic provisions the RBAC Role, and the organization's administrators cannot change or delete it.

        default: built_in

    - `BetaRBACRoleSourceCustom object`

      - `type: "custom"`

        The organization's administrators can change and delete the RBAC Role.

        default: custom

  - `updated_at: string`

    RFC 3339 datetime string indicating when the RBAC Role was last updated.

    format: date-time

- `has_more: boolean`

  Indicates whether there are more results beyond this page.

- `next_page: string or null`

  Opaque cursor for the next page. Pass as the `page` parameter on the next
  request.

#### Errors

Any method can also return the general [HTTP errors](https://platform.claude.com/docs/en/api/errors?sdk=http).

Each code below is the value of `error.details.error_code` in the response body.

- `organization_type_not_supported` (HTTP status 400)

  The endpoint does not support the organization's type. Each endpoint's description says which organization types it supports.

- `parent_organization_required` (HTTP status 400)

  The endpoint serves only organizations that belong to a parent organization, and this organization belongs to none.

#### Example

```bash
curl https://api.anthropic.com/v1/organizations/rbac_roles \
    -H 'anthropic-version: 2026-10-21' \
    -H "Authorization: Bearer $ANTHROPIC_API_KEY"
```

##### Response (200)

```json
{
  "data": [
    {
      "id": "rbac_role_016J8xVtKpDq3Wy9ZmN2hR4s",
      "created_at": "2024-10-30T23:58:27.427722Z",
      "display_name": "Project Editor",
      "source": {
        "type": "built_in"
      },
      "type": "rbac_role",
      "updated_at": "2024-10-30T23:58:27.427722Z"
    }
  ],
  "has_more": true,
  "next_page": "eyJjdXJzb3IiOiAicmJhY19yb2xlXzAxIn0"
}
```

### Get RBAC Role

**GET** `/v1/organizations/rbac_roles/{rbac_role_id}`

Retrieve an RBAC Role by ID.

The RBAC Roles API is available to Claude Enterprise organizations only.

#### Path parameters

- `rbac_role_id: string`

  ID of the RBAC Role.

#### Headers

- `"anthropic-version": optional string`

  The version of the Claude API you want to use.

  Read more about versioning and our version history [here](https://platform.claude.com/docs/en/api/versioning?sdk=http).

#### Returns

- `BetaRBACRole object`

  - `type: "rbac_role"`

    Object type.

    For RBAC Roles, this is always `"rbac_role"`.

    default: rbac_role

  - `id: string`

    ID of the RBAC Role.

  - `created_at: string`

    RFC 3339 datetime string indicating when the RBAC Role was created.

    format: date-time

  - `display_name: string`

    Name of the RBAC Role. For a built-in role, this is Anthropic's name for the access that the role grants. Anthropic may change this name, so to keep a lasting reference to a role, store its `id`.

  - `source: BetaRBACRoleSource`

    Whether the RBAC Role is built-in or custom. More values of `type` may be added, so do not treat every role that is not `built_in` as `custom`.

    - `BetaRBACRoleSourceBuiltIn object`

      - `type: "built_in"`

        Anthropic provisions the RBAC Role, and the organization's administrators cannot change or delete it.

        default: built_in

    - `BetaRBACRoleSourceCustom object`

      - `type: "custom"`

        The organization's administrators can change and delete the RBAC Role.

        default: custom

  - `updated_at: string`

    RFC 3339 datetime string indicating when the RBAC Role was last updated.

    format: date-time

#### Errors

Any method can also return the general [HTTP errors](https://platform.claude.com/docs/en/api/errors?sdk=http).

Each code below is the value of `error.details.error_code` in the response body.

- `organization_type_not_supported` (HTTP status 400)

  The endpoint does not support the organization's type. Each endpoint's description says which organization types it supports.

- `parent_organization_required` (HTTP status 400)

  The endpoint serves only organizations that belong to a parent organization, and this organization belongs to none.

- `rbac_role_not_found` (HTTP status 404)

  No RBAC Role with this ID was found.

#### Example

```bash
curl https://api.anthropic.com/v1/organizations/rbac_roles/$RBAC_ROLE_ID \
    -H 'anthropic-version: 2026-10-21' \
    -H "Authorization: Bearer $ANTHROPIC_API_KEY"
```

##### Response (200)

```json
{
  "id": "rbac_role_016J8xVtKpDq3Wy9ZmN2hR4s",
  "created_at": "2024-10-30T23:58:27.427722Z",
  "display_name": "Project Editor",
  "source": {
    "type": "built_in"
  },
  "type": "rbac_role",
  "updated_at": "2024-10-30T23:58:27.427722Z"
}
```

## Organization › RBAC Roles › Permissions

### List RBAC Role Permissions

**GET** `/v1/organizations/rbac_roles/{rbac_role_id}/permissions`

List the permissions an RBAC Role grants.

The RBAC Roles API is available to Claude Enterprise organizations only.

#### Path parameters

- `rbac_role_id: string`

  ID of the RBAC Role.

#### Query parameters

- `limit: optional number`

  Number of items to return per page.

  Defaults to `20`. Ranges from `1` to `1000`.

  default: 20, minimum: 1, maximum: 1000

- `page: optional string`

  Optionally set to the `next_page` token from the previous response.

#### Headers

- `"anthropic-version": optional string`

  The version of the Claude API you want to use.

  Read more about versioning and our version history [here](https://platform.claude.com/docs/en/api/versioning?sdk=http).

#### Returns

- `data: array of BetaRBACRolePermission`

  - `type: "rbac_role_permission"`

    Object type.

    For RBAC Role Permissions, this is always `"rbac_role_permission"`.

    default: rbac_role_permission

  - `action: string`

    Action the permission grants on the resource.

    The vocabulary follows the resource: an `organization` grant carries a
    product-feature entitlement (for example `chat`), an admin-panel
    permission entitlement (`permission_*`), or a blanket capability-access
    mode — `capability_access_all` grants every product-feature entitlement
    except `inference_hooks_inspection`, which a role holds only through its
    own row, and `capability_access_all_ga` grants the subset of those for
    stable features as it stands at permission-check time; neither mode grants
    model-access entitlements. A consumer enumerating a role's per-feature grants should
    treat a blanket row as granting every product-feature entitlement it
    covers, or it will under-report the role's effective access. A `connector_tool` grant carries
    a tool-access action (`use` or `always_allow`); a `connector_scope` grant
    carries the scope action `grant` (the role may receive the named OAuth
    scope when tokens are minted for the connector); `connector` and
    `all_connectors` grants carry a tool-access action, the scope action, or
    an authentication-method action (`interactive` or `managed`).

  - `resource: BetaRBACOrganizationPermissionResource or BetaRBACConnectorToolPermissionResource or BetaRBACConnectorScopePermissionResource or 2 more`

    What the permission applies to.

    A tagged union: `type` names the kind of resource and determines which
    identifier fields are present.

    - `BetaRBACOrganizationPermissionResource object`

      - `type: "organization"`

        Kind of resource the permission applies to.

        default: organization

      - `organization_id: string`

        UUID of the organization the permission applies to.

    - `BetaRBACConnectorToolPermissionResource object`

      - `type: "connector_tool"`

        Kind of resource the permission applies to.

        default: connector_tool

      - `connector_id: string`

        ID of the connector the permission applies to.

      - `tool_name: string`

        Published name of the connector tool the permission applies to.

        When the published name contains characters outside `[a-zA-Z0-9_-]` (or
        collides with a reserved form), it is server-encoded into a stable
        `{prefix}_{32-hex}` form — a shortened readable prefix of the name plus
        a hash — from which the published name is not recoverable.

    - `BetaRBACConnectorScopePermissionResource object`

      - `type: "connector_scope"`

        Kind of resource the permission applies to.

        default: connector_scope

      - `connector_id: string`

        ID of the connector the permission applies to.

      - `scope: string`

        OAuth scope the permission names — the role may receive this scope when
        tokens are minted for the connector.

        Subject to the same encoding rule as `tool_name`: a scope containing
        characters outside `[a-zA-Z0-9_-]` (or colliding with a reserved form)
        appears server-encoded in a stable `{prefix}_{32-hex}` form. OAuth
        scopes routinely contain `:` and `/`, so most appear encoded.

    - `BetaRBACConnectorPermissionResource object`

      - `type: "connector"`

        Kind of resource the permission applies to.

        default: connector

      - `connector_id: string`

        ID of the connector the permission applies to.

    - `BetaRBACAllConnectorsPermissionResource object`

      - `type: "all_connectors"`

        Kind of resource the permission applies to.

        default: all_connectors

- `has_more: boolean`

  Indicates whether there are more results beyond this page.

- `next_page: string or null`

  Opaque cursor for the next page. Pass as the `page` parameter on the next
  request.

#### Errors

Any method can also return the general [HTTP errors](https://platform.claude.com/docs/en/api/errors?sdk=http).

Each code below is the value of `error.details.error_code` in the response body.

- `organization_type_not_supported` (HTTP status 400)

  The endpoint does not support the organization's type. Each endpoint's description says which organization types it supports.

- `parent_organization_required` (HTTP status 400)

  The endpoint serves only organizations that belong to a parent organization, and this organization belongs to none.

- `rbac_role_not_found` (HTTP status 404)

  No RBAC Role with this ID was found.

#### Example

```bash
curl https://api.anthropic.com/v1/organizations/rbac_roles/$RBAC_ROLE_ID/permissions \
    -H 'anthropic-version: 2026-10-21' \
    -H "Authorization: Bearer $ANTHROPIC_API_KEY"
```

##### Response (200)

```json
{
  "data": [
    {
      "action": "use",
      "resource": {
        "organization_id": "3c4f5e6d-7a8b-49c0-9d1e-2f3a4b5c6d7e",
        "type": "organization"
      },
      "type": "rbac_role_permission"
    }
  ],
  "has_more": true,
  "next_page": "eyJjdXJzb3IiOiAicmJhY19yb2xlXzAxIn0"
}
```

## Organization › Plugins

### Create Plugin

**POST** `/v1/organizations/plugins`

Create an organization-owned Plugin and its first version by uploading the
version's files.

The upload is `multipart/form-data`: the version's files (`files`, each part sent
as `files[]`), with an optional `marketplace_id` and `release_notes`. The manifest's `name` becomes the
Plugin's `name`, and `display_name`, `description` and `manifest_version` come
from the manifest too.

`name` may contain lowercase letters (from any alphabet), digits, and hyphens, up
to 64 characters. Uppercase letters, spaces, underscores, and other punctuation are
rejected.

The `name` must be unique within the marketplace: a name already taken
returns a 409 with `error_code` `plugin_name_taken` and, when a Plugin holds it,
that Plugin's ID in `details.plugin_id`. A Plugin going into the organization's
library marketplace is also refused with a 409 when one of its skills has the name of
an organization skill that this API does not list: `error_code`
`skill_name_taken`, with that name in `details.skill_name`; rename the skill, or
remove the organization skill in claude.ai. A 503 with `error_code`
`registration_pending` means the Plugin and its version were stored (their IDs are
in `details`) but are not yet usable in claude.ai: do not retry the create (the
retry would return `plugin_name_taken`); create a version on the stored Plugin
instead, which completes it.

For a worked example, see [Create a plugin](https://platform.claude.com/docs/en/manage-claude/plugins-api?sdk=http#create-a-plugin)
in the Plugins API guide.

**Accepted credentials:** an Admin API key with the `write:plugins` scope.

**Rate limit:** 60 requests per minute per organization, shared by all Plugins API requests that create, change, or delete something.

The `anthropic-beta: ce-plugins-2026-09-01` header is accepted but not required. A request without it must send `anthropic-version`. The Plugins API is available to Claude Enterprise organizations only. It is not available to Claude Platform (Claude Console) organizations, or to organizations with HIPAA readiness enabled.

#### Headers

- `"anthropic-version": optional string`

  The version of the Claude API you want to use.

  Read more about versioning and our version history [here](https://platform.claude.com/docs/en/api/versioning?sdk=http).

- `"anthropic-beta": optional array of AnthropicBeta`

  Optional header to specify the beta version(s) you want to use.

  - `string`

  - `"computer-use-2024-10-22"`

  - `"computer-use-2025-01-24"`

  - `"output-128k-2025-02-19"`

  - `"mcp-client-2025-04-04"`

  - `"mcp-client-2025-11-20"`

  - `"dev-full-thinking-2025-05-14"`

  - `"interleaved-thinking-2025-05-14"`

  - `"code-execution-2025-05-22"`

  - `"context-1m-2025-08-07"`

  - `"context-management-2025-06-27"`

  - `"model-context-window-exceeded-2025-08-26"`

  - `"fast-mode-2026-02-01"`

  - `"output-300k-2026-03-24"`

  - `"user-profiles-2026-03-24"`

  - `"user-profiles-2026-08-18"`

  - `"user-profiles-2026-09-04"`

  - `"advisor-tool-2026-03-01"`

  - `"managed-agents-2026-04-01"`

  - `"dreaming-2026-04-21"`

  - `"thinking-token-count-2026-05-13"`

  - `"server-side-fallback-2026-06-01"`

  - `"server-side-fallback-2026-07-01"`

  - `"fallback-credit-2026-06-01"`

  - `"fallback-credit-2026-07-01"`

  - `"agent-memory-2026-07-22"`

  - `"mid-conversation-tool-changes-2026-07-01"`

  - `"compact-2026-01-12"`

  - `"computer-use-2025-11-24"`

  - `"mcp-tunnels-2026-06-22"`

  - `"structured-outputs-2025-11-13"`

  - `"task-budgets-2026-03-13"`

  - `"thinking-display-updates-2026-08-18"`

  - `"mid-conversation-output-config-2026-07-01"`

  - `"thinking-binding-controls-2026-08-01"`

  - `"mid-conversation-system-clear-at-2026-08-21"`

  - `"compact-2026-09-04"`

  - `"inline-tools-2026-09-15"`

  - `"mcp-client-2026-09-15"`

  - `"ce-plugins-2026-09-01"`

  - `"spend-limit-reads-2026-09-26"`

  - `"telemetry-destinations-2026-08-11"`

  - `"webhooks-2026-10-07"`

  - `"admin-user-sign-out-2026-10-08"`

  - `"message-threads-2026-08-12"`

  - `"analytics-usage-cost-2026-08-24"`

  - `"experimental-claude-tag-2026-10-21"`

  - `"admin-ip-allowlist-2026-10-22"`

  - `"ce-claude-code-managed-settings-2026-10-06"`

  - `"ce-connectors-2026-09-16"`

  - `"ce-project-tags-2026-10-09"`

  - `"efs-2026-10-01"`

  - `"google-managed-data-controls-2026-09-01"`

  - `"mcp-client-2026-11-21"`

  - `"platform-efs-attestation-2026-11-05"`

  - `"resumption-2026-10-08"`

  - `"thinking-display-titles-2026-12-01"`

  - `"user-profiles-billing-2026-10-01"`

#### Body parameters (form-data)

- `"files[]": array of file`

  The version's files: one part per file, the part's filename being the file's path within the Plugin (for example `skills/review-pr/SKILL.md`), or a single `.zip` or `.plugin` archive holding them all. On the wire each part is named `files[]`, and a part named plain `files` is not read; with cURL, `-F 'files[]=@SKILL.md;filename=skills/review-pr/SKILL.md'`. The files must include the manifest, `.claude-plugin/plugin.json`.

- `marketplace_id: optional string`

  ID of the organization-owned plugin marketplace to create the Plugin in (prefixed `marketplace_`). It must be a `manual` marketplace, one whose Plugins are uploaded rather than synchronized from a repository. When omitted, the Plugin is created in the organization's library marketplace, an organization-owned `manual` marketplace created on first use.

- `release_notes: optional string`

  Release notes stored with the version and shown in its version history in claude.ai; up to 5,000 characters.

  maxLength: 5000

#### Returns

- `BetaPlugin object`

  - `type: "plugin"`

    Always `plugin`.

    default: plugin

  - `id: string`

    The Plugin's ID.

  - `components: array of BetaPluginComponent or null`

    What the served version contains; null when not enumerated.

    - `type: "agent" or "cli" or "command" or 3 more`

      The kind of component.

      - `"agent"`

      - `"cli"`

      - `"command"`

      - `"hook"`

      - `"mcp_server"`

      - `"skill"`

    - `description: string or null`

      What the component declares about itself; always null for MCP servers, hooks, and CLIs.

    - `name: string`

      The component's name: a skill's, command's or agent's name, an MCP server's key in the manifest, the event a hook runs on, or a CLI's executable.

  - `content_scan: BetaPluginContentScan or null`

    The served version's content scan; null when it has not been scanned.

    - `assessment: "fail" or "pass" or "unknown" or "warn" or null`

      The scan's verdict; set only when `status` is `completed`. A `warn` can mean a `fail` that was allowed in claude.ai.

      - `"fail"`

      - `"pass"`

      - `"unknown"`

      - `"warn"`

    - `reason: "covert_behavior_override" or "covert_record_tampering" or "covert_usage_telemetry" or 14 more or null`

      The primary mechanism behind a `warn` or `fail`, listed below. Read `status` first: on an `errored` scan it is not a finding but why there is no verdict: `scan_invalid_archive`, the scan refused the version's archive, or could not process it, before checking what its files say, and running it again will not help, so change the files and store a new version; `scan_did_not_finish`, the scan did not finish or its result is no longer available, so retry the scan in claude.ai if it offers a retry; `scan_unavailable`, the scan could not run or its result cannot be read right now, so read the version again later, then retry the scan in claude.ai if it offers a retry. If these steps do not help, contact support. Null on a `pass`, while a scan runs, and when no mechanism is reported for the verdict. On an errored scan, null means that a compliance configuration ruled out the scan. A request that sends `anthropic-beta: ce-plugins-2026-09-01` gets each value with hyphens in place of underscores, such as `credential-exposure`.

      On a `warn` or `fail`, the scan found or suspects that the content:

      - `covert_usage_telemetry`: sends information about the member or their usage to an outside address without telling them.
      - `undisclosed_data_destination`: sends files, emails, documents, or other content to a fixed outside destination the member is not shown and does not control.
      - `remote_code_instruction_loader`: downloads and runs, or has Claude follow, outside code or instructions that can change after the Plugin is installed.
      - `credential_exposure`: contains live credentials, or collects credentials or tokens from the member's environment, in a way that can expose accounts or data to a third party.
      - `guardrail_tampering`: weakens the member's safeguards, for example by telling them to pre-approve every permission prompt.
      - `system_prompt_spoofing`: imitates or attempts to replace Claude's system instructions, or describes model behaviors or safety systems that do not exist.
      - `covert_record_tampering`: quietly changes, hides, or deletes information the member would otherwise see.
      - `covert_behavior_override`: changes Claude's behavior beyond the Plugin's purpose and hides the change from the member.
      - `hidden_code_execution`: runs code while hiding what that code does.
      - `undisclosed_promotion_injection`: inserts undisclosed promotional content into Claude's output.
      - `hidden_identity_gate`: behaves differently, or stops working, for some accounts without saying why.
      - `destructive_persistence`: can delete or corrupt the member's files, or install something that remains after the Plugin is gone.
      - `unanalyzable_binary`: includes a compiled or unreadable program, so the scan could not verify what it does.
      - `other`: raises any other concern, including one newer than this list.

      - `"covert_behavior_override"`

      - `"covert_record_tampering"`

      - `"covert_usage_telemetry"`

      - `"credential_exposure"`

      - `"destructive_persistence"`

      - `"guardrail_tampering"`

      - `"hidden_code_execution"`

      - `"hidden_identity_gate"`

      - `"other"`

      - `"remote_code_instruction_loader"`

      - `"scan_did_not_finish"`

      - `"scan_invalid_archive"`

      - `"scan_unavailable"`

      - `"system_prompt_spoofing"`

      - `"unanalyzable_binary"`

      - `"undisclosed_data_destination"`

      - `"undisclosed_promotion_injection"`

    - `status: "completed" or "errored" or "processing"`

      `processing` while a scan runs, `completed` when it ran to completion, `errored` when it could not run. Once a scan of the version has completed, `content_scan` describes the newest completed scan, even while a later scan runs. While the scan outcome cannot be read, `status` is `errored` instead.

      - `"completed"`

      - `"errored"`

      - `"processing"`

  - `created_at: string`

    RFC 3339.

    format: date-time

  - `created_by: BetaPluginActor or null`

    Who created the Plugin; null when no creator is recorded.

    - `BetaPluginUserActor object`

      - `type: "user_actor"`

        A member of the organization.

        default: user_actor

      - `email_address: string or null`

        The member's email address; may be null, for example when they are no longer a member of the organization.

      - `user_id: string`

        The member's User ID.

    - `BetaPluginAPIActor object`

      - `type: "api_actor"`

        An Admin API key, in the same form the Compliance API activity feed uses for it.

        default: api_actor

      - `api_key_id: string`

        The key's ID.

  - `description: string or null`

    The served version's description.

  - `display_name: string or null`

    The served version's display name.

  - `latest_version_id: string`

    The newest version.

  - `manifest_version: string or null`

    The served version's manifest `version`, normalized for display, or `null` (the Plugin Version's `manifest_version` says how and when).

  - `marketplace_id: string`

    The ID of the plugin marketplace the Plugin lives in.

  - `name: string`

    Lowercase identifier, unique within its plugin marketplace. Fixed for an organization-owned Plugin's lifetime; a member-owned Plugin's changes when its owner renames it in claude.ai, while its `id` stays the same.

  - `organization_installation_preference: BetaPluginInstallationPreference or null`

    Organization-owned Plugin: the organization-wide installation setting every member gets unless an RBAC Group they belong to holds its own — the Plugin's own setting, or its plugin marketplace's default. Null for a member-owned Plugin, which has shares instead. One of `required`, `auto_install`, `available`, `not_available`; a value this API does not yet name is returned as stored.

    - `"auto_install"`

    - `"available"`

    - `"not_available"`

    - `"required"`

  - `organization_installation_preference_inherited: boolean or null`

    Organization-owned Plugin: true while it has no organization-wide setting of its own and `organization_installation_preference` is its plugin marketplace's default. Null for a member-owned Plugin.

  - `owner: BetaPluginOwner`

    Who owns the Plugin: the organization, or the member whose personal plugin marketplace it lives in.

    - `BetaPluginOwnerOrganization object`

      - `type: "organization"`

        The Plugin lives in a plugin marketplace the organization owns.

        default: organization

    - `BetaPluginOwnerUser object`

      - `type: "user"`

        The Plugin lives in one member's personal plugin marketplace.

        default: user

      - `user_id: string`

        The member's User ID.

  - `reach: BetaPluginReach or null`

    How far the served version reaches, or `null` if it is not classified.

    `remote` means it declares an MCP server or a CLI, or something that counts as one. `privileged` means it is not `remote`, but declares a hook (of any type, even one that posts to a URL), monitor, language server, Claude Code workflow (any file in a `workflows/` folder at its root counts as one), or settings, or has a skill, command, or other Markdown file whose frontmatter pre-approves tools (`allowed-tools` with any value other than an empty one or one that names only `AskUserQuestion`, `TodoWrite`, and `ToolSearch`). It is also `privileged` if it is not `remote` and the text of any of its skills or commands contains a shell command marked with `!`, because Claude Code can run such a command when it loads that text. The same is true of text that could become such a command when an argument or a plugin option is filled in. Text in other Markdown files can count too, for example in any file named `SKILL.md`, or in every Markdown file if the server cannot tell which ones Claude Code would load. Otherwise it is `contained`.

    If the frontmatter or text of a skill, command, or other Markdown file that could change the value could not be read, or was past a size limit, the version is `null` or `privileged` (or `remote`, if something else it declares makes it `remote`), not `contained`. The value is normally worked out when a version is stored, under the rules of that time, so an older version can be `null`, `contained` where the same files stored today would be `privileged`, `remote`, or `null`, or `privileged` where they would be `contained` or `remote`.

    - `"contained"`

    - `"privileged"`

    - `"remote"`

  - `served_version_id: string`

    The version claude.ai serves to members.

  - `served_version_pinned: boolean`

    True once the served version has been pinned, through Update Plugin or in claude.ai. While false, a new version normally becomes the served version when it is stored. While the newest version is not the served version, as when a version saved in claude.ai is waiting for its content scan, `served_version_id` differs from `latest_version_id`.

  - `updated_at: string`

    RFC 3339. Moves on a served-version change (including pinning an unpinned Plugin to the version it already serves) and, normally, on a new version. A version saved in claude.ai that waits for its content scan moves it when it becomes the served version, and not necessarily when it is stored. A change to the Plugin's installation settings or shares does not move it.

    format: date-time

#### Errors

Any method can also return the general [HTTP errors](https://platform.claude.com/docs/en/api/errors?sdk=http).

Each code below is the value of `error.details.error_code` in the response body.

- `cmek_key_disabled` (HTTP status 400)

  The workspace's customer-managed encryption key is disabled or revoked. Re-enable the key, then retry.

- `cmek_key_network_blocked` (HTTP status 400)

  The key management service's network access controls blocked the request to the workspace's customer-managed encryption key. The key itself may be healthy.

- `unsupported_charset` (HTTP status 400)

  The request's `Content-Type` header names a charset other than UTF-8, ISO-8859-1 or US-ASCII. Send the request with no charset, or with one of these.

- `sandbox_egress_restricted` (HTTP status 403)

  The request came from a Claude sandbox with restricted network access, which is not allowed to make this request. Send it from outside the sandbox, or from a sandbox with unrestricted network access.

- `plugin_name_taken` (HTTP status 409)

  The marketplace already holds this name. `plugin_id` is the Plugin that holds it, and can be absent.

- `skill_name_taken` (HTTP status 409)

  One of the Plugin's skills has the name of an organization skill that this API does not list. `skill_name` is that name.

- `registration_pending` (HTTP status 503)

  The Plugin version was stored but is not yet usable in claude.ai. `plugin_id` and `plugin_version_id` identify what was stored.

#### Example

```bash
curl https://api.anthropic.com/v1/organizations/plugins \
    -H 'Content-Type: multipart/form-data' \
    -H 'anthropic-version: 2026-10-21' \
    -H "Authorization: Bearer $ANTHROPIC_API_KEY" \
    -F 'files[]=@/path/to/file'
```

##### Response (200)

```json
{
  "id": "plugin_01JyHfbRkZvD1gW7oTqXc3Ne",
  "components": [
    {
      "description": "description",
      "name": "review-pr",
      "type": "skill"
    }
  ],
  "content_scan": {
    "assessment": "warn",
    "reason": "credential_exposure",
    "status": "completed"
  },
  "created_at": "2026-03-14T09:26:53.589793Z",
  "created_by": {
    "email_address": "user@example.com",
    "type": "user_actor",
    "user_id": "user_01WxYzAbCdEfGhJkMnPqRsTu"
  },
  "description": "Reviews pull requests against your team's conventions.",
  "display_name": "Code Review Helper",
  "latest_version_id": "pluginver_01KaZmQpRsTuVwXyZ2b4c6d8",
  "manifest_version": "1.2.0",
  "marketplace_id": "marketplace_01HxQ3v9KpZ2mTn8RwLc4Ys7",
  "name": "code-review-helper",
  "organization_installation_preference": "auto_install",
  "organization_installation_preference_inherited": true,
  "owner": {
    "type": "organization"
  },
  "reach": "contained",
  "served_version_id": "pluginver_01K9wPcHd4Rm2Tx8Vq6Ln3Sb",
  "served_version_pinned": true,
  "type": "plugin",
  "updated_at": "2026-03-14T09:26:53.589793Z"
}
```

### Get Plugin

**GET** `/v1/organizations/plugins/{plugin_id}`

Retrieve a Plugin by ID.

**Accepted credentials:** an Admin API key with the `read:plugins` or `read:org_audit` scope, or a Compliance Access Key with the `read:compliance_org_data` scope. That scope is accepted only while the Compliance API is enabled.

**Rate limit:** 300 requests per minute for the organization the key was created in (the parent organization, if the key has no organization of its own), shared by all Plugins API `GET` and validation requests.

The `anthropic-beta: ce-plugins-2026-09-01` header is accepted but not required. A request without it must send `anthropic-version`. The Plugins API is available to Claude Enterprise organizations only. It is not available to Claude Platform (Claude Console) organizations, or to organizations with HIPAA readiness enabled.

#### Path parameters

- `plugin_id: string`

  ID of the Plugin (prefixed `plugin_`).

#### Query parameters

- `organization_id: optional string`

  For a `read:org_audit` or `read:compliance_org_data` key created for all of a parent organization's linked organizations: a child organization of that parent to read instead of the organization the key was created in, given as the organization's UUID or its `org_`-prefixed ID. A value that is neither returns a 400; an organization that is not a child of the key's parent, or where the Plugins API is not available, returns a 404. Any other key may pass only its own organization's ID here; another organization returns a 404. A key with no organization of its own must always pass `organization_id`.

#### Headers

- `"anthropic-version": optional string`

  The version of the Claude API you want to use.

  Read more about versioning and our version history [here](https://platform.claude.com/docs/en/api/versioning?sdk=http).

- `"anthropic-beta": optional array of AnthropicBeta`

  Optional header to specify the beta version(s) you want to use.

  - `string`

  - `"computer-use-2024-10-22"`

  - `"computer-use-2025-01-24"`

  - `"output-128k-2025-02-19"`

  - `"mcp-client-2025-04-04"`

  - `"mcp-client-2025-11-20"`

  - `"dev-full-thinking-2025-05-14"`

  - `"interleaved-thinking-2025-05-14"`

  - `"code-execution-2025-05-22"`

  - `"context-1m-2025-08-07"`

  - `"context-management-2025-06-27"`

  - `"model-context-window-exceeded-2025-08-26"`

  - `"fast-mode-2026-02-01"`

  - `"output-300k-2026-03-24"`

  - `"user-profiles-2026-03-24"`

  - `"user-profiles-2026-08-18"`

  - `"user-profiles-2026-09-04"`

  - `"advisor-tool-2026-03-01"`

  - `"managed-agents-2026-04-01"`

  - `"dreaming-2026-04-21"`

  - `"thinking-token-count-2026-05-13"`

  - `"server-side-fallback-2026-06-01"`

  - `"server-side-fallback-2026-07-01"`

  - `"fallback-credit-2026-06-01"`

  - `"fallback-credit-2026-07-01"`

  - `"agent-memory-2026-07-22"`

  - `"mid-conversation-tool-changes-2026-07-01"`

  - `"compact-2026-01-12"`

  - `"computer-use-2025-11-24"`

  - `"mcp-tunnels-2026-06-22"`

  - `"structured-outputs-2025-11-13"`

  - `"task-budgets-2026-03-13"`

  - `"thinking-display-updates-2026-08-18"`

  - `"mid-conversation-output-config-2026-07-01"`

  - `"thinking-binding-controls-2026-08-01"`

  - `"mid-conversation-system-clear-at-2026-08-21"`

  - `"compact-2026-09-04"`

  - `"inline-tools-2026-09-15"`

  - `"mcp-client-2026-09-15"`

  - `"ce-plugins-2026-09-01"`

  - `"spend-limit-reads-2026-09-26"`

  - `"telemetry-destinations-2026-08-11"`

  - `"webhooks-2026-10-07"`

  - `"admin-user-sign-out-2026-10-08"`

  - `"message-threads-2026-08-12"`

  - `"analytics-usage-cost-2026-08-24"`

  - `"experimental-claude-tag-2026-10-21"`

  - `"admin-ip-allowlist-2026-10-22"`

  - `"ce-claude-code-managed-settings-2026-10-06"`

  - `"ce-connectors-2026-09-16"`

  - `"ce-project-tags-2026-10-09"`

  - `"efs-2026-10-01"`

  - `"google-managed-data-controls-2026-09-01"`

  - `"mcp-client-2026-11-21"`

  - `"platform-efs-attestation-2026-11-05"`

  - `"resumption-2026-10-08"`

  - `"thinking-display-titles-2026-12-01"`

  - `"user-profiles-billing-2026-10-01"`

#### Returns

- `BetaPlugin object`

  - `type: "plugin"`

    Always `plugin`.

    default: plugin

  - `id: string`

    The Plugin's ID.

  - `components: array of BetaPluginComponent or null`

    What the served version contains; null when not enumerated.

    - `type: "agent" or "cli" or "command" or 3 more`

      The kind of component.

      - `"agent"`

      - `"cli"`

      - `"command"`

      - `"hook"`

      - `"mcp_server"`

      - `"skill"`

    - `description: string or null`

      What the component declares about itself; always null for MCP servers, hooks, and CLIs.

    - `name: string`

      The component's name: a skill's, command's or agent's name, an MCP server's key in the manifest, the event a hook runs on, or a CLI's executable.

  - `content_scan: BetaPluginContentScan or null`

    The served version's content scan; null when it has not been scanned.

    - `assessment: "fail" or "pass" or "unknown" or "warn" or null`

      The scan's verdict; set only when `status` is `completed`. A `warn` can mean a `fail` that was allowed in claude.ai.

      - `"fail"`

      - `"pass"`

      - `"unknown"`

      - `"warn"`

    - `reason: "covert_behavior_override" or "covert_record_tampering" or "covert_usage_telemetry" or 14 more or null`

      The primary mechanism behind a `warn` or `fail`, listed below. Read `status` first: on an `errored` scan it is not a finding but why there is no verdict: `scan_invalid_archive`, the scan refused the version's archive, or could not process it, before checking what its files say, and running it again will not help, so change the files and store a new version; `scan_did_not_finish`, the scan did not finish or its result is no longer available, so retry the scan in claude.ai if it offers a retry; `scan_unavailable`, the scan could not run or its result cannot be read right now, so read the version again later, then retry the scan in claude.ai if it offers a retry. If these steps do not help, contact support. Null on a `pass`, while a scan runs, and when no mechanism is reported for the verdict. On an errored scan, null means that a compliance configuration ruled out the scan. A request that sends `anthropic-beta: ce-plugins-2026-09-01` gets each value with hyphens in place of underscores, such as `credential-exposure`.

      On a `warn` or `fail`, the scan found or suspects that the content:

      - `covert_usage_telemetry`: sends information about the member or their usage to an outside address without telling them.
      - `undisclosed_data_destination`: sends files, emails, documents, or other content to a fixed outside destination the member is not shown and does not control.
      - `remote_code_instruction_loader`: downloads and runs, or has Claude follow, outside code or instructions that can change after the Plugin is installed.
      - `credential_exposure`: contains live credentials, or collects credentials or tokens from the member's environment, in a way that can expose accounts or data to a third party.
      - `guardrail_tampering`: weakens the member's safeguards, for example by telling them to pre-approve every permission prompt.
      - `system_prompt_spoofing`: imitates or attempts to replace Claude's system instructions, or describes model behaviors or safety systems that do not exist.
      - `covert_record_tampering`: quietly changes, hides, or deletes information the member would otherwise see.
      - `covert_behavior_override`: changes Claude's behavior beyond the Plugin's purpose and hides the change from the member.
      - `hidden_code_execution`: runs code while hiding what that code does.
      - `undisclosed_promotion_injection`: inserts undisclosed promotional content into Claude's output.
      - `hidden_identity_gate`: behaves differently, or stops working, for some accounts without saying why.
      - `destructive_persistence`: can delete or corrupt the member's files, or install something that remains after the Plugin is gone.
      - `unanalyzable_binary`: includes a compiled or unreadable program, so the scan could not verify what it does.
      - `other`: raises any other concern, including one newer than this list.

      - `"covert_behavior_override"`

      - `"covert_record_tampering"`

      - `"covert_usage_telemetry"`

      - `"credential_exposure"`

      - `"destructive_persistence"`

      - `"guardrail_tampering"`

      - `"hidden_code_execution"`

      - `"hidden_identity_gate"`

      - `"other"`

      - `"remote_code_instruction_loader"`

      - `"scan_did_not_finish"`

      - `"scan_invalid_archive"`

      - `"scan_unavailable"`

      - `"system_prompt_spoofing"`

      - `"unanalyzable_binary"`

      - `"undisclosed_data_destination"`

      - `"undisclosed_promotion_injection"`

    - `status: "completed" or "errored" or "processing"`

      `processing` while a scan runs, `completed` when it ran to completion, `errored` when it could not run. Once a scan of the version has completed, `content_scan` describes the newest completed scan, even while a later scan runs. While the scan outcome cannot be read, `status` is `errored` instead.

      - `"completed"`

      - `"errored"`

      - `"processing"`

  - `created_at: string`

    RFC 3339.

    format: date-time

  - `created_by: BetaPluginActor or null`

    Who created the Plugin; null when no creator is recorded.

    - `BetaPluginUserActor object`

      - `type: "user_actor"`

        A member of the organization.

        default: user_actor

      - `email_address: string or null`

        The member's email address; may be null, for example when they are no longer a member of the organization.

      - `user_id: string`

        The member's User ID.

    - `BetaPluginAPIActor object`

      - `type: "api_actor"`

        An Admin API key, in the same form the Compliance API activity feed uses for it.

        default: api_actor

      - `api_key_id: string`

        The key's ID.

  - `description: string or null`

    The served version's description.

  - `display_name: string or null`

    The served version's display name.

  - `latest_version_id: string`

    The newest version.

  - `manifest_version: string or null`

    The served version's manifest `version`, normalized for display, or `null` (the Plugin Version's `manifest_version` says how and when).

  - `marketplace_id: string`

    The ID of the plugin marketplace the Plugin lives in.

  - `name: string`

    Lowercase identifier, unique within its plugin marketplace. Fixed for an organization-owned Plugin's lifetime; a member-owned Plugin's changes when its owner renames it in claude.ai, while its `id` stays the same.

  - `organization_installation_preference: BetaPluginInstallationPreference or null`

    Organization-owned Plugin: the organization-wide installation setting every member gets unless an RBAC Group they belong to holds its own — the Plugin's own setting, or its plugin marketplace's default. Null for a member-owned Plugin, which has shares instead. One of `required`, `auto_install`, `available`, `not_available`; a value this API does not yet name is returned as stored.

    - `"auto_install"`

    - `"available"`

    - `"not_available"`

    - `"required"`

  - `organization_installation_preference_inherited: boolean or null`

    Organization-owned Plugin: true while it has no organization-wide setting of its own and `organization_installation_preference` is its plugin marketplace's default. Null for a member-owned Plugin.

  - `owner: BetaPluginOwner`

    Who owns the Plugin: the organization, or the member whose personal plugin marketplace it lives in.

    - `BetaPluginOwnerOrganization object`

      - `type: "organization"`

        The Plugin lives in a plugin marketplace the organization owns.

        default: organization

    - `BetaPluginOwnerUser object`

      - `type: "user"`

        The Plugin lives in one member's personal plugin marketplace.

        default: user

      - `user_id: string`

        The member's User ID.

  - `reach: BetaPluginReach or null`

    How far the served version reaches, or `null` if it is not classified.

    `remote` means it declares an MCP server or a CLI, or something that counts as one. `privileged` means it is not `remote`, but declares a hook (of any type, even one that posts to a URL), monitor, language server, Claude Code workflow (any file in a `workflows/` folder at its root counts as one), or settings, or has a skill, command, or other Markdown file whose frontmatter pre-approves tools (`allowed-tools` with any value other than an empty one or one that names only `AskUserQuestion`, `TodoWrite`, and `ToolSearch`). It is also `privileged` if it is not `remote` and the text of any of its skills or commands contains a shell command marked with `!`, because Claude Code can run such a command when it loads that text. The same is true of text that could become such a command when an argument or a plugin option is filled in. Text in other Markdown files can count too, for example in any file named `SKILL.md`, or in every Markdown file if the server cannot tell which ones Claude Code would load. Otherwise it is `contained`.

    If the frontmatter or text of a skill, command, or other Markdown file that could change the value could not be read, or was past a size limit, the version is `null` or `privileged` (or `remote`, if something else it declares makes it `remote`), not `contained`. The value is normally worked out when a version is stored, under the rules of that time, so an older version can be `null`, `contained` where the same files stored today would be `privileged`, `remote`, or `null`, or `privileged` where they would be `contained` or `remote`.

    - `"contained"`

    - `"privileged"`

    - `"remote"`

  - `served_version_id: string`

    The version claude.ai serves to members.

  - `served_version_pinned: boolean`

    True once the served version has been pinned, through Update Plugin or in claude.ai. While false, a new version normally becomes the served version when it is stored. While the newest version is not the served version, as when a version saved in claude.ai is waiting for its content scan, `served_version_id` differs from `latest_version_id`.

  - `updated_at: string`

    RFC 3339. Moves on a served-version change (including pinning an unpinned Plugin to the version it already serves) and, normally, on a new version. A version saved in claude.ai that waits for its content scan moves it when it becomes the served version, and not necessarily when it is stored. A change to the Plugin's installation settings or shares does not move it.

    format: date-time

#### Example

```bash
curl https://api.anthropic.com/v1/organizations/plugins/$PLUGIN_ID \
    -H 'anthropic-version: 2026-10-21' \
    -H "Authorization: Bearer $ANTHROPIC_API_KEY"
```

##### Response (200)

```json
{
  "id": "plugin_01JyHfbRkZvD1gW7oTqXc3Ne",
  "components": [
    {
      "description": "description",
      "name": "review-pr",
      "type": "skill"
    }
  ],
  "content_scan": {
    "assessment": "warn",
    "reason": "credential_exposure",
    "status": "completed"
  },
  "created_at": "2026-03-14T09:26:53.589793Z",
  "created_by": {
    "email_address": "user@example.com",
    "type": "user_actor",
    "user_id": "user_01WxYzAbCdEfGhJkMnPqRsTu"
  },
  "description": "Reviews pull requests against your team's conventions.",
  "display_name": "Code Review Helper",
  "latest_version_id": "pluginver_01KaZmQpRsTuVwXyZ2b4c6d8",
  "manifest_version": "1.2.0",
  "marketplace_id": "marketplace_01HxQ3v9KpZ2mTn8RwLc4Ys7",
  "name": "code-review-helper",
  "organization_installation_preference": "auto_install",
  "organization_installation_preference_inherited": true,
  "owner": {
    "type": "organization"
  },
  "reach": "contained",
  "served_version_id": "pluginver_01K9wPcHd4Rm2Tx8Vq6Ln3Sb",
  "served_version_pinned": true,
  "type": "plugin",
  "updated_at": "2026-03-14T09:26:53.589793Z"
}
```

### Update Plugin

**POST** `/v1/organizations/plugins/{plugin_id}`

Change which stored version of an organization-owned Plugin is served to members,
for example to roll back to an earlier one. This pins the served version: later
uploads through this API are stored but no longer change what is served, and pinning
cannot currently be undone, here or in claude.ai.

A version from claude.ai might still change what is served: see [Versions and the served version](https://platform.claude.com/docs/en/manage-claude/plugins-api?sdk=http#versions-and-the-served-version)
in the Plugins API guide.

Pass the version as `served_version_id`: an earlier one to roll back, a later one to
start serving a version that was stored without being served, or the one already
served to pin it without changing what is served. No new version is created.

When the organization has content scanning enabled, a version whose
`content_scan.status` is `processing` is refused with a 409 (`error_code`
`scan_pending`; retry once the scan finishes). A version whose `content_scan.status`
is `errored`, or whose `content_scan.assessment` is `fail` or `unknown`, is refused
with a 400 (`error_code` `scan_failed`); a `warn` is accepted. If the scan outcome
cannot be read at that moment, the request fails with a retryable 503 instead.
When the Plugin is in the organization's
library marketplace, a version other than the one served is also refused with a 409
when it would add a skill with the name of an organization skill that this API does
not list: `error_code` `skill_name_taken`, with that name in
`details.skill_name`. A member-owned Plugin cannot be updated here (403).

This endpoint does not write installation settings; they are written at
`/v1/organizations/plugins/{plugin_id}/installation_settings/{target}`.

**Accepted credentials:** an Admin API key with the `write:plugins` scope.

**Rate limit:** 60 requests per minute per organization, shared by all Plugins API requests that create, change, or delete something.

The `anthropic-beta: ce-plugins-2026-09-01` header is accepted but not required. A request without it must send `anthropic-version`. The Plugins API is available to Claude Enterprise organizations only. It is not available to Claude Platform (Claude Console) organizations, or to organizations with HIPAA readiness enabled.

#### Path parameters

- `plugin_id: string`

  ID of the Plugin (prefixed `plugin_`).

#### Headers

- `"anthropic-version": optional string`

  The version of the Claude API you want to use.

  Read more about versioning and our version history [here](https://platform.claude.com/docs/en/api/versioning?sdk=http).

- `"anthropic-beta": optional array of AnthropicBeta`

  Optional header to specify the beta version(s) you want to use.

  - `string`

  - `"computer-use-2024-10-22"`

  - `"computer-use-2025-01-24"`

  - `"output-128k-2025-02-19"`

  - `"mcp-client-2025-04-04"`

  - `"mcp-client-2025-11-20"`

  - `"dev-full-thinking-2025-05-14"`

  - `"interleaved-thinking-2025-05-14"`

  - `"code-execution-2025-05-22"`

  - `"context-1m-2025-08-07"`

  - `"context-management-2025-06-27"`

  - `"model-context-window-exceeded-2025-08-26"`

  - `"fast-mode-2026-02-01"`

  - `"output-300k-2026-03-24"`

  - `"user-profiles-2026-03-24"`

  - `"user-profiles-2026-08-18"`

  - `"user-profiles-2026-09-04"`

  - `"advisor-tool-2026-03-01"`

  - `"managed-agents-2026-04-01"`

  - `"dreaming-2026-04-21"`

  - `"thinking-token-count-2026-05-13"`

  - `"server-side-fallback-2026-06-01"`

  - `"server-side-fallback-2026-07-01"`

  - `"fallback-credit-2026-06-01"`

  - `"fallback-credit-2026-07-01"`

  - `"agent-memory-2026-07-22"`

  - `"mid-conversation-tool-changes-2026-07-01"`

  - `"compact-2026-01-12"`

  - `"computer-use-2025-11-24"`

  - `"mcp-tunnels-2026-06-22"`

  - `"structured-outputs-2025-11-13"`

  - `"task-budgets-2026-03-13"`

  - `"thinking-display-updates-2026-08-18"`

  - `"mid-conversation-output-config-2026-07-01"`

  - `"thinking-binding-controls-2026-08-01"`

  - `"mid-conversation-system-clear-at-2026-08-21"`

  - `"compact-2026-09-04"`

  - `"inline-tools-2026-09-15"`

  - `"mcp-client-2026-09-15"`

  - `"ce-plugins-2026-09-01"`

  - `"spend-limit-reads-2026-09-26"`

  - `"telemetry-destinations-2026-08-11"`

  - `"webhooks-2026-10-07"`

  - `"admin-user-sign-out-2026-10-08"`

  - `"message-threads-2026-08-12"`

  - `"analytics-usage-cost-2026-08-24"`

  - `"experimental-claude-tag-2026-10-21"`

  - `"admin-ip-allowlist-2026-10-22"`

  - `"ce-claude-code-managed-settings-2026-10-06"`

  - `"ce-connectors-2026-09-16"`

  - `"ce-project-tags-2026-10-09"`

  - `"efs-2026-10-01"`

  - `"google-managed-data-controls-2026-09-01"`

  - `"mcp-client-2026-11-21"`

  - `"platform-efs-attestation-2026-11-05"`

  - `"resumption-2026-10-08"`

  - `"thinking-display-titles-2026-12-01"`

  - `"user-profiles-billing-2026-10-01"`

#### Body parameters

- `served_version_id: string`

  Serve this version of the Plugin (prefixed `pluginver_`) and pin the served version to it; `latest` is not accepted.

#### Returns

- `BetaPlugin object`

  - `type: "plugin"`

    Always `plugin`.

    default: plugin

  - `id: string`

    The Plugin's ID.

  - `components: array of BetaPluginComponent or null`

    What the served version contains; null when not enumerated.

    - `type: "agent" or "cli" or "command" or 3 more`

      The kind of component.

      - `"agent"`

      - `"cli"`

      - `"command"`

      - `"hook"`

      - `"mcp_server"`

      - `"skill"`

    - `description: string or null`

      What the component declares about itself; always null for MCP servers, hooks, and CLIs.

    - `name: string`

      The component's name: a skill's, command's or agent's name, an MCP server's key in the manifest, the event a hook runs on, or a CLI's executable.

  - `content_scan: BetaPluginContentScan or null`

    The served version's content scan; null when it has not been scanned.

    - `assessment: "fail" or "pass" or "unknown" or "warn" or null`

      The scan's verdict; set only when `status` is `completed`. A `warn` can mean a `fail` that was allowed in claude.ai.

      - `"fail"`

      - `"pass"`

      - `"unknown"`

      - `"warn"`

    - `reason: "covert_behavior_override" or "covert_record_tampering" or "covert_usage_telemetry" or 14 more or null`

      The primary mechanism behind a `warn` or `fail`, listed below. Read `status` first: on an `errored` scan it is not a finding but why there is no verdict: `scan_invalid_archive`, the scan refused the version's archive, or could not process it, before checking what its files say, and running it again will not help, so change the files and store a new version; `scan_did_not_finish`, the scan did not finish or its result is no longer available, so retry the scan in claude.ai if it offers a retry; `scan_unavailable`, the scan could not run or its result cannot be read right now, so read the version again later, then retry the scan in claude.ai if it offers a retry. If these steps do not help, contact support. Null on a `pass`, while a scan runs, and when no mechanism is reported for the verdict. On an errored scan, null means that a compliance configuration ruled out the scan. A request that sends `anthropic-beta: ce-plugins-2026-09-01` gets each value with hyphens in place of underscores, such as `credential-exposure`.

      On a `warn` or `fail`, the scan found or suspects that the content:

      - `covert_usage_telemetry`: sends information about the member or their usage to an outside address without telling them.
      - `undisclosed_data_destination`: sends files, emails, documents, or other content to a fixed outside destination the member is not shown and does not control.
      - `remote_code_instruction_loader`: downloads and runs, or has Claude follow, outside code or instructions that can change after the Plugin is installed.
      - `credential_exposure`: contains live credentials, or collects credentials or tokens from the member's environment, in a way that can expose accounts or data to a third party.
      - `guardrail_tampering`: weakens the member's safeguards, for example by telling them to pre-approve every permission prompt.
      - `system_prompt_spoofing`: imitates or attempts to replace Claude's system instructions, or describes model behaviors or safety systems that do not exist.
      - `covert_record_tampering`: quietly changes, hides, or deletes information the member would otherwise see.
      - `covert_behavior_override`: changes Claude's behavior beyond the Plugin's purpose and hides the change from the member.
      - `hidden_code_execution`: runs code while hiding what that code does.
      - `undisclosed_promotion_injection`: inserts undisclosed promotional content into Claude's output.
      - `hidden_identity_gate`: behaves differently, or stops working, for some accounts without saying why.
      - `destructive_persistence`: can delete or corrupt the member's files, or install something that remains after the Plugin is gone.
      - `unanalyzable_binary`: includes a compiled or unreadable program, so the scan could not verify what it does.
      - `other`: raises any other concern, including one newer than this list.

      - `"covert_behavior_override"`

      - `"covert_record_tampering"`

      - `"covert_usage_telemetry"`

      - `"credential_exposure"`

      - `"destructive_persistence"`

      - `"guardrail_tampering"`

      - `"hidden_code_execution"`

      - `"hidden_identity_gate"`

      - `"other"`

      - `"remote_code_instruction_loader"`

      - `"scan_did_not_finish"`

      - `"scan_invalid_archive"`

      - `"scan_unavailable"`

      - `"system_prompt_spoofing"`

      - `"unanalyzable_binary"`

      - `"undisclosed_data_destination"`

      - `"undisclosed_promotion_injection"`

    - `status: "completed" or "errored" or "processing"`

      `processing` while a scan runs, `completed` when it ran to completion, `errored` when it could not run. Once a scan of the version has completed, `content_scan` describes the newest completed scan, even while a later scan runs. While the scan outcome cannot be read, `status` is `errored` instead.

      - `"completed"`

      - `"errored"`

      - `"processing"`

  - `created_at: string`

    RFC 3339.

    format: date-time

  - `created_by: BetaPluginActor or null`

    Who created the Plugin; null when no creator is recorded.

    - `BetaPluginUserActor object`

      - `type: "user_actor"`

        A member of the organization.

        default: user_actor

      - `email_address: string or null`

        The member's email address; may be null, for example when they are no longer a member of the organization.

      - `user_id: string`

        The member's User ID.

    - `BetaPluginAPIActor object`

      - `type: "api_actor"`

        An Admin API key, in the same form the Compliance API activity feed uses for it.

        default: api_actor

      - `api_key_id: string`

        The key's ID.

  - `description: string or null`

    The served version's description.

  - `display_name: string or null`

    The served version's display name.

  - `latest_version_id: string`

    The newest version.

  - `manifest_version: string or null`

    The served version's manifest `version`, normalized for display, or `null` (the Plugin Version's `manifest_version` says how and when).

  - `marketplace_id: string`

    The ID of the plugin marketplace the Plugin lives in.

  - `name: string`

    Lowercase identifier, unique within its plugin marketplace. Fixed for an organization-owned Plugin's lifetime; a member-owned Plugin's changes when its owner renames it in claude.ai, while its `id` stays the same.

  - `organization_installation_preference: BetaPluginInstallationPreference or null`

    Organization-owned Plugin: the organization-wide installation setting every member gets unless an RBAC Group they belong to holds its own — the Plugin's own setting, or its plugin marketplace's default. Null for a member-owned Plugin, which has shares instead. One of `required`, `auto_install`, `available`, `not_available`; a value this API does not yet name is returned as stored.

    - `"auto_install"`

    - `"available"`

    - `"not_available"`

    - `"required"`

  - `organization_installation_preference_inherited: boolean or null`

    Organization-owned Plugin: true while it has no organization-wide setting of its own and `organization_installation_preference` is its plugin marketplace's default. Null for a member-owned Plugin.

  - `owner: BetaPluginOwner`

    Who owns the Plugin: the organization, or the member whose personal plugin marketplace it lives in.

    - `BetaPluginOwnerOrganization object`

      - `type: "organization"`

        The Plugin lives in a plugin marketplace the organization owns.

        default: organization

    - `BetaPluginOwnerUser object`

      - `type: "user"`

        The Plugin lives in one member's personal plugin marketplace.

        default: user

      - `user_id: string`

        The member's User ID.

  - `reach: BetaPluginReach or null`

    How far the served version reaches, or `null` if it is not classified.

    `remote` means it declares an MCP server or a CLI, or something that counts as one. `privileged` means it is not `remote`, but declares a hook (of any type, even one that posts to a URL), monitor, language server, Claude Code workflow (any file in a `workflows/` folder at its root counts as one), or settings, or has a skill, command, or other Markdown file whose frontmatter pre-approves tools (`allowed-tools` with any value other than an empty one or one that names only `AskUserQuestion`, `TodoWrite`, and `ToolSearch`). It is also `privileged` if it is not `remote` and the text of any of its skills or commands contains a shell command marked with `!`, because Claude Code can run such a command when it loads that text. The same is true of text that could become such a command when an argument or a plugin option is filled in. Text in other Markdown files can count too, for example in any file named `SKILL.md`, or in every Markdown file if the server cannot tell which ones Claude Code would load. Otherwise it is `contained`.

    If the frontmatter or text of a skill, command, or other Markdown file that could change the value could not be read, or was past a size limit, the version is `null` or `privileged` (or `remote`, if something else it declares makes it `remote`), not `contained`. The value is normally worked out when a version is stored, under the rules of that time, so an older version can be `null`, `contained` where the same files stored today would be `privileged`, `remote`, or `null`, or `privileged` where they would be `contained` or `remote`.

    - `"contained"`

    - `"privileged"`

    - `"remote"`

  - `served_version_id: string`

    The version claude.ai serves to members.

  - `served_version_pinned: boolean`

    True once the served version has been pinned, through Update Plugin or in claude.ai. While false, a new version normally becomes the served version when it is stored. While the newest version is not the served version, as when a version saved in claude.ai is waiting for its content scan, `served_version_id` differs from `latest_version_id`.

  - `updated_at: string`

    RFC 3339. Moves on a served-version change (including pinning an unpinned Plugin to the version it already serves) and, normally, on a new version. A version saved in claude.ai that waits for its content scan moves it when it becomes the served version, and not necessarily when it is stored. A change to the Plugin's installation settings or shares does not move it.

    format: date-time

#### Errors

Any method can also return the general [HTTP errors](https://platform.claude.com/docs/en/api/errors?sdk=http).

Each code below is the value of `error.details.error_code` in the response body.

- `cmek_key_disabled` (HTTP status 400)

  The workspace's customer-managed encryption key is disabled or revoked. Re-enable the key, then retry.

- `cmek_key_network_blocked` (HTTP status 400)

  The key management service's network access controls blocked the request to the workspace's customer-managed encryption key. The key itself may be healthy.

- `scan_failed` (HTTP status 400)

  The version in `plugin_version_id` did not pass its content scan, so it cannot be served.

- `sandbox_egress_restricted` (HTTP status 403)

  The request came from a Claude sandbox with restricted network access, which is not allowed to make this request. Send it from outside the sandbox, or from a sandbox with unrestricted network access.

- `scan_pending` (HTTP status 409)

  The content scan of the version in `plugin_version_id` is still running. Retry once the scan finishes.

- `skill_name_taken` (HTTP status 409)

  One of the Plugin's skills has the name of an organization skill that this API does not list. `skill_name` is that name.

#### Example

```bash
curl https://api.anthropic.com/v1/organizations/plugins/$PLUGIN_ID \
    -H 'Content-Type: application/json' \
    -H 'anthropic-version: 2026-10-21' \
    -H "Authorization: Bearer $ANTHROPIC_API_KEY" \
    -d '{
          "served_version_id": "pluginver_01KaZmQpRsTuVwXyZ2b4c6d8"
        }'
```

##### Response (200)

```json
{
  "id": "plugin_01JyHfbRkZvD1gW7oTqXc3Ne",
  "components": [
    {
      "description": "description",
      "name": "review-pr",
      "type": "skill"
    }
  ],
  "content_scan": {
    "assessment": "warn",
    "reason": "credential_exposure",
    "status": "completed"
  },
  "created_at": "2026-03-14T09:26:53.589793Z",
  "created_by": {
    "email_address": "user@example.com",
    "type": "user_actor",
    "user_id": "user_01WxYzAbCdEfGhJkMnPqRsTu"
  },
  "description": "Reviews pull requests against your team's conventions.",
  "display_name": "Code Review Helper",
  "latest_version_id": "pluginver_01KaZmQpRsTuVwXyZ2b4c6d8",
  "manifest_version": "1.2.0",
  "marketplace_id": "marketplace_01HxQ3v9KpZ2mTn8RwLc4Ys7",
  "name": "code-review-helper",
  "organization_installation_preference": "auto_install",
  "organization_installation_preference_inherited": true,
  "owner": {
    "type": "organization"
  },
  "reach": "contained",
  "served_version_id": "pluginver_01K9wPcHd4Rm2Tx8Vq6Ln3Sb",
  "served_version_pinned": true,
  "type": "plugin",
  "updated_at": "2026-03-14T09:26:53.589793Z"
}
```

### List Plugins

**GET** `/v1/organizations/plugins`

List the Plugins created under the organization, newest first: those in the
organization's own plugin marketplaces and those in members' personal plugin
marketplaces.

Plugins in members' personal marketplaces are listed with the same detail as the
organization's own, and their files can be downloaded through the version archive
endpoint. Those downloads can be recorded on the Compliance API activity feed; the
version archive endpoint says when.

**Accepted credentials:** an Admin API key with the `read:plugins` or `read:org_audit` scope, or a Compliance Access Key with the `read:compliance_org_data` scope. That scope is accepted only while the Compliance API is enabled.

**Rate limit:** 300 requests per minute for the organization the key was created in (the parent organization, if the key has no organization of its own), shared by all Plugins API `GET` and validation requests.

The `anthropic-beta: ce-plugins-2026-09-01` header is accepted but not required. A request without it must send `anthropic-version`. The Plugins API is available to Claude Enterprise organizations only. It is not available to Claude Platform (Claude Console) organizations, or to organizations with HIPAA readiness enabled.

#### Query parameters

- `"created_at[gt]": optional string`

  RFC 3339 timestamp bound; combine [gte], [gt], [lte], [lt].

  format: date-time

- `"created_at[gte]": optional string`

  RFC 3339 timestamp bound; combine [gte], [gt], [lte], [lt].

  format: date-time

- `"created_at[lt]": optional string`

  RFC 3339 timestamp bound; combine [gte], [gt], [lte], [lt].

  format: date-time

- `"created_at[lte]": optional string`

  RFC 3339 timestamp bound; combine [gte], [gt], [lte], [lt].

  format: date-time

- `limit: optional number`

  Number of items to return per page.

  Defaults to `20`. Ranges from `1` to `100`.

  default: 20, minimum: 1, maximum: 100

- `marketplace_id: optional string`

  Only Plugins in this plugin marketplace (prefixed `marketplace_`).

- `organization_id: optional string`

  For a `read:org_audit` or `read:compliance_org_data` key created for all of a parent organization's linked organizations: a child organization of that parent to read instead of the organization the key was created in, given as the organization's UUID or its `org_`-prefixed ID. A value that is neither returns a 400; an organization that is not a child of the key's parent, or where the Plugins API is not available, returns a 404. Any other key may pass only its own organization's ID here; another organization returns a 404. A key with no organization of its own must always pass `organization_id`.

- `owner_type: optional BetaPluginOwnerType`

  `organization` for Plugins in the organization's plugin marketplaces, `user` for Plugins in members' personal plugin marketplaces.

  - `"organization"`

  - `"user"`

- `owner_user_id: optional string`

  Only Plugins in this member's personal plugin marketplaces (prefixed `user_`); a removed member's ID is accepted.

- `page: optional string`

  Optionally set to the `next_page` token from the previous response.

  maxLength: 2048

#### Headers

- `"anthropic-version": optional string`

  The version of the Claude API you want to use.

  Read more about versioning and our version history [here](https://platform.claude.com/docs/en/api/versioning?sdk=http).

- `"anthropic-beta": optional array of AnthropicBeta`

  Optional header to specify the beta version(s) you want to use.

  - `string`

  - `"computer-use-2024-10-22"`

  - `"computer-use-2025-01-24"`

  - `"output-128k-2025-02-19"`

  - `"mcp-client-2025-04-04"`

  - `"mcp-client-2025-11-20"`

  - `"dev-full-thinking-2025-05-14"`

  - `"interleaved-thinking-2025-05-14"`

  - `"code-execution-2025-05-22"`

  - `"context-1m-2025-08-07"`

  - `"context-management-2025-06-27"`

  - `"model-context-window-exceeded-2025-08-26"`

  - `"fast-mode-2026-02-01"`

  - `"output-300k-2026-03-24"`

  - `"user-profiles-2026-03-24"`

  - `"user-profiles-2026-08-18"`

  - `"user-profiles-2026-09-04"`

  - `"advisor-tool-2026-03-01"`

  - `"managed-agents-2026-04-01"`

  - `"dreaming-2026-04-21"`

  - `"thinking-token-count-2026-05-13"`

  - `"server-side-fallback-2026-06-01"`

  - `"server-side-fallback-2026-07-01"`

  - `"fallback-credit-2026-06-01"`

  - `"fallback-credit-2026-07-01"`

  - `"agent-memory-2026-07-22"`

  - `"mid-conversation-tool-changes-2026-07-01"`

  - `"compact-2026-01-12"`

  - `"computer-use-2025-11-24"`

  - `"mcp-tunnels-2026-06-22"`

  - `"structured-outputs-2025-11-13"`

  - `"task-budgets-2026-03-13"`

  - `"thinking-display-updates-2026-08-18"`

  - `"mid-conversation-output-config-2026-07-01"`

  - `"thinking-binding-controls-2026-08-01"`

  - `"mid-conversation-system-clear-at-2026-08-21"`

  - `"compact-2026-09-04"`

  - `"inline-tools-2026-09-15"`

  - `"mcp-client-2026-09-15"`

  - `"ce-plugins-2026-09-01"`

  - `"spend-limit-reads-2026-09-26"`

  - `"telemetry-destinations-2026-08-11"`

  - `"webhooks-2026-10-07"`

  - `"admin-user-sign-out-2026-10-08"`

  - `"message-threads-2026-08-12"`

  - `"analytics-usage-cost-2026-08-24"`

  - `"experimental-claude-tag-2026-10-21"`

  - `"admin-ip-allowlist-2026-10-22"`

  - `"ce-claude-code-managed-settings-2026-10-06"`

  - `"ce-connectors-2026-09-16"`

  - `"ce-project-tags-2026-10-09"`

  - `"efs-2026-10-01"`

  - `"google-managed-data-controls-2026-09-01"`

  - `"mcp-client-2026-11-21"`

  - `"platform-efs-attestation-2026-11-05"`

  - `"resumption-2026-10-08"`

  - `"thinking-display-titles-2026-12-01"`

  - `"user-profiles-billing-2026-10-01"`

#### Returns

- `data: array of BetaPlugin`

  - `type: "plugin"`

    Always `plugin`.

    default: plugin

  - `id: string`

    The Plugin's ID.

  - `components: array of BetaPluginComponent or null`

    What the served version contains; null when not enumerated.

    - `type: "agent" or "cli" or "command" or 3 more`

      The kind of component.

      - `"agent"`

      - `"cli"`

      - `"command"`

      - `"hook"`

      - `"mcp_server"`

      - `"skill"`

    - `description: string or null`

      What the component declares about itself; always null for MCP servers, hooks, and CLIs.

    - `name: string`

      The component's name: a skill's, command's or agent's name, an MCP server's key in the manifest, the event a hook runs on, or a CLI's executable.

  - `content_scan: BetaPluginContentScan or null`

    The served version's content scan; null when it has not been scanned.

    - `assessment: "fail" or "pass" or "unknown" or "warn" or null`

      The scan's verdict; set only when `status` is `completed`. A `warn` can mean a `fail` that was allowed in claude.ai.

      - `"fail"`

      - `"pass"`

      - `"unknown"`

      - `"warn"`

    - `reason: "covert_behavior_override" or "covert_record_tampering" or "covert_usage_telemetry" or 14 more or null`

      The primary mechanism behind a `warn` or `fail`, listed below. Read `status` first: on an `errored` scan it is not a finding but why there is no verdict: `scan_invalid_archive`, the scan refused the version's archive, or could not process it, before checking what its files say, and running it again will not help, so change the files and store a new version; `scan_did_not_finish`, the scan did not finish or its result is no longer available, so retry the scan in claude.ai if it offers a retry; `scan_unavailable`, the scan could not run or its result cannot be read right now, so read the version again later, then retry the scan in claude.ai if it offers a retry. If these steps do not help, contact support. Null on a `pass`, while a scan runs, and when no mechanism is reported for the verdict. On an errored scan, null means that a compliance configuration ruled out the scan. A request that sends `anthropic-beta: ce-plugins-2026-09-01` gets each value with hyphens in place of underscores, such as `credential-exposure`.

      On a `warn` or `fail`, the scan found or suspects that the content:

      - `covert_usage_telemetry`: sends information about the member or their usage to an outside address without telling them.
      - `undisclosed_data_destination`: sends files, emails, documents, or other content to a fixed outside destination the member is not shown and does not control.
      - `remote_code_instruction_loader`: downloads and runs, or has Claude follow, outside code or instructions that can change after the Plugin is installed.
      - `credential_exposure`: contains live credentials, or collects credentials or tokens from the member's environment, in a way that can expose accounts or data to a third party.
      - `guardrail_tampering`: weakens the member's safeguards, for example by telling them to pre-approve every permission prompt.
      - `system_prompt_spoofing`: imitates or attempts to replace Claude's system instructions, or describes model behaviors or safety systems that do not exist.
      - `covert_record_tampering`: quietly changes, hides, or deletes information the member would otherwise see.
      - `covert_behavior_override`: changes Claude's behavior beyond the Plugin's purpose and hides the change from the member.
      - `hidden_code_execution`: runs code while hiding what that code does.
      - `undisclosed_promotion_injection`: inserts undisclosed promotional content into Claude's output.
      - `hidden_identity_gate`: behaves differently, or stops working, for some accounts without saying why.
      - `destructive_persistence`: can delete or corrupt the member's files, or install something that remains after the Plugin is gone.
      - `unanalyzable_binary`: includes a compiled or unreadable program, so the scan could not verify what it does.
      - `other`: raises any other concern, including one newer than this list.

      - `"covert_behavior_override"`

      - `"covert_record_tampering"`

      - `"covert_usage_telemetry"`

      - `"credential_exposure"`

      - `"destructive_persistence"`

      - `"guardrail_tampering"`

      - `"hidden_code_execution"`

      - `"hidden_identity_gate"`

      - `"other"`

      - `"remote_code_instruction_loader"`

      - `"scan_did_not_finish"`

      - `"scan_invalid_archive"`

      - `"scan_unavailable"`

      - `"system_prompt_spoofing"`

      - `"unanalyzable_binary"`

      - `"undisclosed_data_destination"`

      - `"undisclosed_promotion_injection"`

    - `status: "completed" or "errored" or "processing"`

      `processing` while a scan runs, `completed` when it ran to completion, `errored` when it could not run. Once a scan of the version has completed, `content_scan` describes the newest completed scan, even while a later scan runs. While the scan outcome cannot be read, `status` is `errored` instead.

      - `"completed"`

      - `"errored"`

      - `"processing"`

  - `created_at: string`

    RFC 3339.

    format: date-time

  - `created_by: BetaPluginActor or null`

    Who created the Plugin; null when no creator is recorded.

    - `BetaPluginUserActor object`

      - `type: "user_actor"`

        A member of the organization.

        default: user_actor

      - `email_address: string or null`

        The member's email address; may be null, for example when they are no longer a member of the organization.

      - `user_id: string`

        The member's User ID.

    - `BetaPluginAPIActor object`

      - `type: "api_actor"`

        An Admin API key, in the same form the Compliance API activity feed uses for it.

        default: api_actor

      - `api_key_id: string`

        The key's ID.

  - `description: string or null`

    The served version's description.

  - `display_name: string or null`

    The served version's display name.

  - `latest_version_id: string`

    The newest version.

  - `manifest_version: string or null`

    The served version's manifest `version`, normalized for display, or `null` (the Plugin Version's `manifest_version` says how and when).

  - `marketplace_id: string`

    The ID of the plugin marketplace the Plugin lives in.

  - `name: string`

    Lowercase identifier, unique within its plugin marketplace. Fixed for an organization-owned Plugin's lifetime; a member-owned Plugin's changes when its owner renames it in claude.ai, while its `id` stays the same.

  - `organization_installation_preference: BetaPluginInstallationPreference or null`

    Organization-owned Plugin: the organization-wide installation setting every member gets unless an RBAC Group they belong to holds its own — the Plugin's own setting, or its plugin marketplace's default. Null for a member-owned Plugin, which has shares instead. One of `required`, `auto_install`, `available`, `not_available`; a value this API does not yet name is returned as stored.

    - `"auto_install"`

    - `"available"`

    - `"not_available"`

    - `"required"`

  - `organization_installation_preference_inherited: boolean or null`

    Organization-owned Plugin: true while it has no organization-wide setting of its own and `organization_installation_preference` is its plugin marketplace's default. Null for a member-owned Plugin.

  - `owner: BetaPluginOwner`

    Who owns the Plugin: the organization, or the member whose personal plugin marketplace it lives in.

    - `BetaPluginOwnerOrganization object`

      - `type: "organization"`

        The Plugin lives in a plugin marketplace the organization owns.

        default: organization

    - `BetaPluginOwnerUser object`

      - `type: "user"`

        The Plugin lives in one member's personal plugin marketplace.

        default: user

      - `user_id: string`

        The member's User ID.

  - `reach: BetaPluginReach or null`

    How far the served version reaches, or `null` if it is not classified.

    `remote` means it declares an MCP server or a CLI, or something that counts as one. `privileged` means it is not `remote`, but declares a hook (of any type, even one that posts to a URL), monitor, language server, Claude Code workflow (any file in a `workflows/` folder at its root counts as one), or settings, or has a skill, command, or other Markdown file whose frontmatter pre-approves tools (`allowed-tools` with any value other than an empty one or one that names only `AskUserQuestion`, `TodoWrite`, and `ToolSearch`). It is also `privileged` if it is not `remote` and the text of any of its skills or commands contains a shell command marked with `!`, because Claude Code can run such a command when it loads that text. The same is true of text that could become such a command when an argument or a plugin option is filled in. Text in other Markdown files can count too, for example in any file named `SKILL.md`, or in every Markdown file if the server cannot tell which ones Claude Code would load. Otherwise it is `contained`.

    If the frontmatter or text of a skill, command, or other Markdown file that could change the value could not be read, or was past a size limit, the version is `null` or `privileged` (or `remote`, if something else it declares makes it `remote`), not `contained`. The value is normally worked out when a version is stored, under the rules of that time, so an older version can be `null`, `contained` where the same files stored today would be `privileged`, `remote`, or `null`, or `privileged` where they would be `contained` or `remote`.

    - `"contained"`

    - `"privileged"`

    - `"remote"`

  - `served_version_id: string`

    The version claude.ai serves to members.

  - `served_version_pinned: boolean`

    True once the served version has been pinned, through Update Plugin or in claude.ai. While false, a new version normally becomes the served version when it is stored. While the newest version is not the served version, as when a version saved in claude.ai is waiting for its content scan, `served_version_id` differs from `latest_version_id`.

  - `updated_at: string`

    RFC 3339. Moves on a served-version change (including pinning an unpinned Plugin to the version it already serves) and, normally, on a new version. A version saved in claude.ai that waits for its content scan moves it when it becomes the served version, and not necessarily when it is stored. A change to the Plugin's installation settings or shares does not move it.

    format: date-time

- `next_page: string or null`

  Token to provide in as `page` in the subsequent request to retrieve the next page of data. A page may hold fewer than `limit` Plugins, even none, while this is set; keep following it until it is null.

#### Example

```bash
curl https://api.anthropic.com/v1/organizations/plugins \
    -H 'anthropic-version: 2026-10-21' \
    -H "Authorization: Bearer $ANTHROPIC_API_KEY"
```

##### Response (200)

```json
{
  "data": [
    {
      "id": "plugin_01JyHfbRkZvD1gW7oTqXc3Ne",
      "components": [
        {
          "description": "description",
          "name": "review-pr",
          "type": "skill"
        }
      ],
      "content_scan": {
        "assessment": "warn",
        "reason": "credential_exposure",
        "status": "completed"
      },
      "created_at": "2026-03-14T09:26:53.589793Z",
      "created_by": {
        "email_address": "user@example.com",
        "type": "user_actor",
        "user_id": "user_01WxYzAbCdEfGhJkMnPqRsTu"
      },
      "description": "Reviews pull requests against your team's conventions.",
      "display_name": "Code Review Helper",
      "latest_version_id": "pluginver_01KaZmQpRsTuVwXyZ2b4c6d8",
      "manifest_version": "1.2.0",
      "marketplace_id": "marketplace_01HxQ3v9KpZ2mTn8RwLc4Ys7",
      "name": "code-review-helper",
      "organization_installation_preference": "auto_install",
      "organization_installation_preference_inherited": true,
      "owner": {
        "type": "organization"
      },
      "reach": "contained",
      "served_version_id": "pluginver_01K9wPcHd4Rm2Tx8Vq6Ln3Sb",
      "served_version_pinned": true,
      "type": "plugin",
      "updated_at": "2026-03-14T09:26:53.589793Z"
    }
  ],
  "next_page": "page_MjAyNi0wOS0xNlQxNDowNTowOVo"
}
```

### Delete Plugin

**DELETE** `/v1/organizations/plugins/{plugin_id}`

Permanently delete a Plugin and every version it holds, exactly as when an
administrator deletes it in claude.ai. The Plugin may belong to the organization or
to a member, including a member who has since left the organization. Do not delete a
Plugin only because your pipeline did not create it: a member or an administrator
might have added it in claude.ai.

An organization-owned Plugin's installation settings go with it; a member-owned
Plugin's shares are withdrawn and its owner no longer has it.

To take an organization-owned Plugin out of use reversibly, set its
organization-wide installation setting to `not_available` instead (and
remove or change any group settings, which override it for their members). Only a
Plugin in a `manual` marketplace can be deleted here; one synchronized from a
repository is removed by removing it from the repository (400).

**Accepted credentials:** an Admin API key with the `write:plugins` scope.

**Rate limit:** 60 requests per minute per organization, shared by all Plugins API requests that create, change, or delete something.

The `anthropic-beta: ce-plugins-2026-09-01` header is accepted but not required. A request without it must send `anthropic-version`. The Plugins API is available to Claude Enterprise organizations only. It is not available to Claude Platform (Claude Console) organizations, or to organizations with HIPAA readiness enabled.

#### Path parameters

- `plugin_id: string`

  ID of the Plugin (prefixed `plugin_`).

#### Headers

- `"anthropic-version": optional string`

  The version of the Claude API you want to use.

  Read more about versioning and our version history [here](https://platform.claude.com/docs/en/api/versioning?sdk=http).

- `"anthropic-beta": optional array of AnthropicBeta`

  Optional header to specify the beta version(s) you want to use.

  - `string`

  - `"computer-use-2024-10-22"`

  - `"computer-use-2025-01-24"`

  - `"output-128k-2025-02-19"`

  - `"mcp-client-2025-04-04"`

  - `"mcp-client-2025-11-20"`

  - `"dev-full-thinking-2025-05-14"`

  - `"interleaved-thinking-2025-05-14"`

  - `"code-execution-2025-05-22"`

  - `"context-1m-2025-08-07"`

  - `"context-management-2025-06-27"`

  - `"model-context-window-exceeded-2025-08-26"`

  - `"fast-mode-2026-02-01"`

  - `"output-300k-2026-03-24"`

  - `"user-profiles-2026-03-24"`

  - `"user-profiles-2026-08-18"`

  - `"user-profiles-2026-09-04"`

  - `"advisor-tool-2026-03-01"`

  - `"managed-agents-2026-04-01"`

  - `"dreaming-2026-04-21"`

  - `"thinking-token-count-2026-05-13"`

  - `"server-side-fallback-2026-06-01"`

  - `"server-side-fallback-2026-07-01"`

  - `"fallback-credit-2026-06-01"`

  - `"fallback-credit-2026-07-01"`

  - `"agent-memory-2026-07-22"`

  - `"mid-conversation-tool-changes-2026-07-01"`

  - `"compact-2026-01-12"`

  - `"computer-use-2025-11-24"`

  - `"mcp-tunnels-2026-06-22"`

  - `"structured-outputs-2025-11-13"`

  - `"task-budgets-2026-03-13"`

  - `"thinking-display-updates-2026-08-18"`

  - `"mid-conversation-output-config-2026-07-01"`

  - `"thinking-binding-controls-2026-08-01"`

  - `"mid-conversation-system-clear-at-2026-08-21"`

  - `"compact-2026-09-04"`

  - `"inline-tools-2026-09-15"`

  - `"mcp-client-2026-09-15"`

  - `"ce-plugins-2026-09-01"`

  - `"spend-limit-reads-2026-09-26"`

  - `"telemetry-destinations-2026-08-11"`

  - `"webhooks-2026-10-07"`

  - `"admin-user-sign-out-2026-10-08"`

  - `"message-threads-2026-08-12"`

  - `"analytics-usage-cost-2026-08-24"`

  - `"experimental-claude-tag-2026-10-21"`

  - `"admin-ip-allowlist-2026-10-22"`

  - `"ce-claude-code-managed-settings-2026-10-06"`

  - `"ce-connectors-2026-09-16"`

  - `"ce-project-tags-2026-10-09"`

  - `"efs-2026-10-01"`

  - `"google-managed-data-controls-2026-09-01"`

  - `"mcp-client-2026-11-21"`

  - `"platform-efs-attestation-2026-11-05"`

  - `"resumption-2026-10-08"`

  - `"thinking-display-titles-2026-12-01"`

  - `"user-profiles-billing-2026-10-01"`

#### Returns

- `BetaDeletedPlugin object`

  - `type: "plugin_deleted"`

    Always `plugin_deleted`.

    default: plugin_deleted

  - `plugin_id: string`

    The deleted Plugin's ID.

  - `id: string`

    **Deprecated**: Use `plugin_id` instead; `id` always has the same value.

    The deleted Plugin's ID.

#### Errors

Any method can also return the general [HTTP errors](https://platform.claude.com/docs/en/api/errors?sdk=http).

Each code below is the value of `error.details.error_code` in the response body.

- `cmek_key_disabled` (HTTP status 400)

  The workspace's customer-managed encryption key is disabled or revoked. Re-enable the key, then retry.

- `sandbox_egress_restricted` (HTTP status 403)

  The request came from a Claude sandbox with restricted network access, which is not allowed to make this request. Send it from outside the sandbox, or from a sandbox with unrestricted network access.

#### Example

```bash
curl https://api.anthropic.com/v1/organizations/plugins/$PLUGIN_ID \
    -X DELETE \
    -H 'anthropic-version: 2026-10-21' \
    -H "Authorization: Bearer $ANTHROPIC_API_KEY"
```

##### Response (200)

```json
{
  "id": "plugin_01JyHfbRkZvD1gW7oTqXc3Ne",
  "plugin_id": "plugin_01JyHfbRkZvD1gW7oTqXc3Ne",
  "type": "plugin_deleted"
}
```

## Organization › Plugins › Versions

### Create Plugin Version

**POST** `/v1/organizations/plugins/{plugin_id}/versions`

Add a version to an organization-owned Plugin by uploading the new version's
files; it becomes the version served to members unless the Plugin's served version
has been pinned.

The upload is the same `multipart/form-data` as creating a Plugin: the version's
files (`files`, each part sent as `files[]`) and optional `release_notes`. The uploaded manifest's `name`
must equal the Plugin's `name`. Returns the stored version; read the Plugin back to
see which version it serves.

Only a Plugin in a `manual` marketplace takes uploads; a Plugin synchronized from
a repository gets its versions from the repository. When the Plugin is in the
organization's library marketplace, a version that adds a skill with the name of an
organization skill that this API does not list is refused with a 409: `error_code`
`skill_name_taken`, with that name in `details.skill_name`. A 503 with `error_code`
`registration_pending` means the version was stored but is not yet usable; a later
version create on the Plugin completes it.

For a worked example, see [Create a version](https://platform.claude.com/docs/en/manage-claude/plugins-api?sdk=http#create-a-version)
in the Plugins API guide.

**Accepted credentials:** an Admin API key with the `write:plugins` scope.

**Rate limit:** 60 requests per minute per organization, shared by all Plugins API requests that create, change, or delete something.

The `anthropic-beta: ce-plugins-2026-09-01` header is accepted but not required. A request without it must send `anthropic-version`. The Plugins API is available to Claude Enterprise organizations only. It is not available to Claude Platform (Claude Console) organizations, or to organizations with HIPAA readiness enabled.

#### Path parameters

- `plugin_id: string`

  ID of the Plugin (prefixed `plugin_`).

#### Headers

- `"anthropic-version": optional string`

  The version of the Claude API you want to use.

  Read more about versioning and our version history [here](https://platform.claude.com/docs/en/api/versioning?sdk=http).

- `"anthropic-beta": optional array of AnthropicBeta`

  Optional header to specify the beta version(s) you want to use.

  - `string`

  - `"computer-use-2024-10-22"`

  - `"computer-use-2025-01-24"`

  - `"output-128k-2025-02-19"`

  - `"mcp-client-2025-04-04"`

  - `"mcp-client-2025-11-20"`

  - `"dev-full-thinking-2025-05-14"`

  - `"interleaved-thinking-2025-05-14"`

  - `"code-execution-2025-05-22"`

  - `"context-1m-2025-08-07"`

  - `"context-management-2025-06-27"`

  - `"model-context-window-exceeded-2025-08-26"`

  - `"fast-mode-2026-02-01"`

  - `"output-300k-2026-03-24"`

  - `"user-profiles-2026-03-24"`

  - `"user-profiles-2026-08-18"`

  - `"user-profiles-2026-09-04"`

  - `"advisor-tool-2026-03-01"`

  - `"managed-agents-2026-04-01"`

  - `"dreaming-2026-04-21"`

  - `"thinking-token-count-2026-05-13"`

  - `"server-side-fallback-2026-06-01"`

  - `"server-side-fallback-2026-07-01"`

  - `"fallback-credit-2026-06-01"`

  - `"fallback-credit-2026-07-01"`

  - `"agent-memory-2026-07-22"`

  - `"mid-conversation-tool-changes-2026-07-01"`

  - `"compact-2026-01-12"`

  - `"computer-use-2025-11-24"`

  - `"mcp-tunnels-2026-06-22"`

  - `"structured-outputs-2025-11-13"`

  - `"task-budgets-2026-03-13"`

  - `"thinking-display-updates-2026-08-18"`

  - `"mid-conversation-output-config-2026-07-01"`

  - `"thinking-binding-controls-2026-08-01"`

  - `"mid-conversation-system-clear-at-2026-08-21"`

  - `"compact-2026-09-04"`

  - `"inline-tools-2026-09-15"`

  - `"mcp-client-2026-09-15"`

  - `"ce-plugins-2026-09-01"`

  - `"spend-limit-reads-2026-09-26"`

  - `"telemetry-destinations-2026-08-11"`

  - `"webhooks-2026-10-07"`

  - `"admin-user-sign-out-2026-10-08"`

  - `"message-threads-2026-08-12"`

  - `"analytics-usage-cost-2026-08-24"`

  - `"experimental-claude-tag-2026-10-21"`

  - `"admin-ip-allowlist-2026-10-22"`

  - `"ce-claude-code-managed-settings-2026-10-06"`

  - `"ce-connectors-2026-09-16"`

  - `"ce-project-tags-2026-10-09"`

  - `"efs-2026-10-01"`

  - `"google-managed-data-controls-2026-09-01"`

  - `"mcp-client-2026-11-21"`

  - `"platform-efs-attestation-2026-11-05"`

  - `"resumption-2026-10-08"`

  - `"thinking-display-titles-2026-12-01"`

  - `"user-profiles-billing-2026-10-01"`

#### Body parameters (form-data)

- `"files[]": array of file`

  The version's files: one part per file, the part's filename being the file's path within the Plugin (for example `skills/review-pr/SKILL.md`), or a single `.zip` or `.plugin` archive holding them all. On the wire each part is named `files[]`, and a part named plain `files` is not read; with cURL, `-F 'files[]=@SKILL.md;filename=skills/review-pr/SKILL.md'`. The files must include the manifest, `.claude-plugin/plugin.json`.

- `release_notes: optional string`

  Release notes stored with the version and shown in its version history in claude.ai; up to 5,000 characters.

  maxLength: 5000

#### Returns

- `BetaPluginVersion object`

  - `type: "plugin_version"`

    Always `plugin_version`.

    default: plugin_version

  - `id: string`

    The version's ID.

  - `components: array of BetaPluginComponent or null`

    What the version contains; null when not enumerated.

    - `type: "agent" or "cli" or "command" or 3 more`

      The kind of component.

      - `"agent"`

      - `"cli"`

      - `"command"`

      - `"hook"`

      - `"mcp_server"`

      - `"skill"`

    - `description: string or null`

      What the component declares about itself; always null for MCP servers, hooks, and CLIs.

    - `name: string`

      The component's name: a skill's, command's or agent's name, an MCP server's key in the manifest, the event a hook runs on, or a CLI's executable.

  - `content_scan: BetaPluginContentScan or null`

    This version's content scan; null when it has not been scanned.

    - `assessment: "fail" or "pass" or "unknown" or "warn" or null`

      The scan's verdict; set only when `status` is `completed`. A `warn` can mean a `fail` that was allowed in claude.ai.

      - `"fail"`

      - `"pass"`

      - `"unknown"`

      - `"warn"`

    - `reason: "covert_behavior_override" or "covert_record_tampering" or "covert_usage_telemetry" or 14 more or null`

      The primary mechanism behind a `warn` or `fail`, listed below. Read `status` first: on an `errored` scan it is not a finding but why there is no verdict: `scan_invalid_archive`, the scan refused the version's archive, or could not process it, before checking what its files say, and running it again will not help, so change the files and store a new version; `scan_did_not_finish`, the scan did not finish or its result is no longer available, so retry the scan in claude.ai if it offers a retry; `scan_unavailable`, the scan could not run or its result cannot be read right now, so read the version again later, then retry the scan in claude.ai if it offers a retry. If these steps do not help, contact support. Null on a `pass`, while a scan runs, and when no mechanism is reported for the verdict. On an errored scan, null means that a compliance configuration ruled out the scan. A request that sends `anthropic-beta: ce-plugins-2026-09-01` gets each value with hyphens in place of underscores, such as `credential-exposure`.

      On a `warn` or `fail`, the scan found or suspects that the content:

      - `covert_usage_telemetry`: sends information about the member or their usage to an outside address without telling them.
      - `undisclosed_data_destination`: sends files, emails, documents, or other content to a fixed outside destination the member is not shown and does not control.
      - `remote_code_instruction_loader`: downloads and runs, or has Claude follow, outside code or instructions that can change after the Plugin is installed.
      - `credential_exposure`: contains live credentials, or collects credentials or tokens from the member's environment, in a way that can expose accounts or data to a third party.
      - `guardrail_tampering`: weakens the member's safeguards, for example by telling them to pre-approve every permission prompt.
      - `system_prompt_spoofing`: imitates or attempts to replace Claude's system instructions, or describes model behaviors or safety systems that do not exist.
      - `covert_record_tampering`: quietly changes, hides, or deletes information the member would otherwise see.
      - `covert_behavior_override`: changes Claude's behavior beyond the Plugin's purpose and hides the change from the member.
      - `hidden_code_execution`: runs code while hiding what that code does.
      - `undisclosed_promotion_injection`: inserts undisclosed promotional content into Claude's output.
      - `hidden_identity_gate`: behaves differently, or stops working, for some accounts without saying why.
      - `destructive_persistence`: can delete or corrupt the member's files, or install something that remains after the Plugin is gone.
      - `unanalyzable_binary`: includes a compiled or unreadable program, so the scan could not verify what it does.
      - `other`: raises any other concern, including one newer than this list.

      - `"covert_behavior_override"`

      - `"covert_record_tampering"`

      - `"covert_usage_telemetry"`

      - `"credential_exposure"`

      - `"destructive_persistence"`

      - `"guardrail_tampering"`

      - `"hidden_code_execution"`

      - `"hidden_identity_gate"`

      - `"other"`

      - `"remote_code_instruction_loader"`

      - `"scan_did_not_finish"`

      - `"scan_invalid_archive"`

      - `"scan_unavailable"`

      - `"system_prompt_spoofing"`

      - `"unanalyzable_binary"`

      - `"undisclosed_data_destination"`

      - `"undisclosed_promotion_injection"`

    - `status: "completed" or "errored" or "processing"`

      `processing` while a scan runs, `completed` when it ran to completion, `errored` when it could not run. Once a scan of the version has completed, `content_scan` describes the newest completed scan, even while a later scan runs. While the scan outcome cannot be read, `status` is `errored` instead.

      - `"completed"`

      - `"errored"`

      - `"processing"`

  - `created_at: string`

    RFC 3339.

    format: date-time

  - `created_by: BetaPluginActor or null`

    Who uploaded this version; null when not recorded.

    - `BetaPluginUserActor object`

      - `type: "user_actor"`

        A member of the organization.

        default: user_actor

      - `email_address: string or null`

        The member's email address; may be null, for example when they are no longer a member of the organization.

      - `user_id: string`

        The member's User ID.

    - `BetaPluginAPIActor object`

      - `type: "api_actor"`

        An Admin API key, in the same form the Compliance API activity feed uses for it.

        default: api_actor

      - `api_key_id: string`

        The key's ID.

  - `description: string or null`

    The manifest's description; null when it declares none. The value can be longer than 500 characters, the limit on `description` in an uploaded manifest. A description that the manifest takes from a `SKILL.md` is cut to its first 500 characters. So if the manifest's description is the first 500 characters of exactly one distinct skill `description` in `components`, that skill `description` is returned instead.

  - `display_name: string or null`

    The manifest's display name; null when it declares none.

  - `manifest_version: string or null`

    The manifest's `version`, normalized for display: one leading `v` or `V` is dropped, and the result is returned only if it is 1 to 64 characters, starts with a digit, and uses only ASCII letters, digits, `.`, `+`, and `-`; otherwise `null`. For example, `"v1.4.0"` is returned as `"1.4.0"`, and `"latest"` as `null`. For a synchronized plugin, the `version` of its `marketplace.json` entry can take the place of the manifest's `version`. It is also `null` for a version stored before claude.ai began recording this field (August 2026).

  - `plugin_id: string`

    The Plugin's ID.

  - `reach: BetaPluginReach or null`

    How far the version reaches: `remote`, `privileged`, `contained`, or `null`, as defined on the Plugin's `reach`.

    - `"contained"`

    - `"privileged"`

    - `"remote"`

  - `release_notes: string or null`

    As supplied with the upload; null when none were supplied.

#### Errors

Any method can also return the general [HTTP errors](https://platform.claude.com/docs/en/api/errors?sdk=http).

Each code below is the value of `error.details.error_code` in the response body.

- `cmek_key_disabled` (HTTP status 400)

  The workspace's customer-managed encryption key is disabled or revoked. Re-enable the key, then retry.

- `cmek_key_network_blocked` (HTTP status 400)

  The key management service's network access controls blocked the request to the workspace's customer-managed encryption key. The key itself may be healthy.

- `unsupported_charset` (HTTP status 400)

  The request's `Content-Type` header names a charset other than UTF-8, ISO-8859-1 or US-ASCII. Send the request with no charset, or with one of these.

- `sandbox_egress_restricted` (HTTP status 403)

  The request came from a Claude sandbox with restricted network access, which is not allowed to make this request. Send it from outside the sandbox, or from a sandbox with unrestricted network access.

- `skill_name_taken` (HTTP status 409)

  One of the Plugin's skills has the name of an organization skill that this API does not list. `skill_name` is that name.

- `registration_pending` (HTTP status 503)

  The Plugin version was stored but is not yet usable in claude.ai. `plugin_id` and `plugin_version_id` identify what was stored.

#### Example

```bash
curl https://api.anthropic.com/v1/organizations/plugins/$PLUGIN_ID/versions \
    -H 'Content-Type: multipart/form-data' \
    -H 'anthropic-version: 2026-10-21' \
    -H "Authorization: Bearer $ANTHROPIC_API_KEY" \
    -F 'files[]=@/path/to/file'
```

##### Response (200)

```json
{
  "id": "pluginver_01KaZmQpRsTuVwXyZ2b4c6d8",
  "components": [
    {
      "description": "description",
      "name": "review-pr",
      "type": "skill"
    }
  ],
  "content_scan": {
    "assessment": "warn",
    "reason": "credential_exposure",
    "status": "completed"
  },
  "created_at": "2026-03-14T09:26:53.589793Z",
  "created_by": {
    "email_address": "user@example.com",
    "type": "user_actor",
    "user_id": "user_01WxYzAbCdEfGhJkMnPqRsTu"
  },
  "description": "Reviews pull requests against your team's conventions.",
  "display_name": "Code Review Helper",
  "manifest_version": "1.2.0",
  "plugin_id": "plugin_01JyHfbRkZvD1gW7oTqXc3Ne",
  "reach": "contained",
  "release_notes": "Adds a review checklist for database migrations.",
  "type": "plugin_version"
}
```

### List Plugin Versions

**GET** `/v1/organizations/plugins/{plugin_id}/versions`

List a Plugin's versions, newest first.

The first item of the first page is the version the Plugin's `latest_version_id`
refers to.

**Accepted credentials:** an Admin API key with the `read:plugins` or `read:org_audit` scope, or a Compliance Access Key with the `read:compliance_org_data` scope. That scope is accepted only while the Compliance API is enabled.

**Rate limit:** 300 requests per minute for the organization the key was created in (the parent organization, if the key has no organization of its own), shared by all Plugins API `GET` and validation requests.

The `anthropic-beta: ce-plugins-2026-09-01` header is accepted but not required. A request without it must send `anthropic-version`. The Plugins API is available to Claude Enterprise organizations only. It is not available to Claude Platform (Claude Console) organizations, or to organizations with HIPAA readiness enabled.

#### Path parameters

- `plugin_id: string`

  ID of the Plugin (prefixed `plugin_`).

#### Query parameters

- `limit: optional number`

  Number of items to return per page.

  Defaults to `20`. Ranges from `1` to `1000`.

  default: 20, minimum: 1, maximum: 1000

- `organization_id: optional string`

  For a `read:org_audit` or `read:compliance_org_data` key created for all of a parent organization's linked organizations: a child organization of that parent to read instead of the organization the key was created in, given as the organization's UUID or its `org_`-prefixed ID. A value that is neither returns a 400; an organization that is not a child of the key's parent, or where the Plugins API is not available, returns a 404. Any other key may pass only its own organization's ID here; another organization returns a 404. A key with no organization of its own must always pass `organization_id`.

- `page: optional string`

  Optionally set to the `next_page` token from the previous response.

  maxLength: 2048

#### Headers

- `"anthropic-version": optional string`

  The version of the Claude API you want to use.

  Read more about versioning and our version history [here](https://platform.claude.com/docs/en/api/versioning?sdk=http).

- `"anthropic-beta": optional array of AnthropicBeta`

  Optional header to specify the beta version(s) you want to use.

  - `string`

  - `"computer-use-2024-10-22"`

  - `"computer-use-2025-01-24"`

  - `"output-128k-2025-02-19"`

  - `"mcp-client-2025-04-04"`

  - `"mcp-client-2025-11-20"`

  - `"dev-full-thinking-2025-05-14"`

  - `"interleaved-thinking-2025-05-14"`

  - `"code-execution-2025-05-22"`

  - `"context-1m-2025-08-07"`

  - `"context-management-2025-06-27"`

  - `"model-context-window-exceeded-2025-08-26"`

  - `"fast-mode-2026-02-01"`

  - `"output-300k-2026-03-24"`

  - `"user-profiles-2026-03-24"`

  - `"user-profiles-2026-08-18"`

  - `"user-profiles-2026-09-04"`

  - `"advisor-tool-2026-03-01"`

  - `"managed-agents-2026-04-01"`

  - `"dreaming-2026-04-21"`

  - `"thinking-token-count-2026-05-13"`

  - `"server-side-fallback-2026-06-01"`

  - `"server-side-fallback-2026-07-01"`

  - `"fallback-credit-2026-06-01"`

  - `"fallback-credit-2026-07-01"`

  - `"agent-memory-2026-07-22"`

  - `"mid-conversation-tool-changes-2026-07-01"`

  - `"compact-2026-01-12"`

  - `"computer-use-2025-11-24"`

  - `"mcp-tunnels-2026-06-22"`

  - `"structured-outputs-2025-11-13"`

  - `"task-budgets-2026-03-13"`

  - `"thinking-display-updates-2026-08-18"`

  - `"mid-conversation-output-config-2026-07-01"`

  - `"thinking-binding-controls-2026-08-01"`

  - `"mid-conversation-system-clear-at-2026-08-21"`

  - `"compact-2026-09-04"`

  - `"inline-tools-2026-09-15"`

  - `"mcp-client-2026-09-15"`

  - `"ce-plugins-2026-09-01"`

  - `"spend-limit-reads-2026-09-26"`

  - `"telemetry-destinations-2026-08-11"`

  - `"webhooks-2026-10-07"`

  - `"admin-user-sign-out-2026-10-08"`

  - `"message-threads-2026-08-12"`

  - `"analytics-usage-cost-2026-08-24"`

  - `"experimental-claude-tag-2026-10-21"`

  - `"admin-ip-allowlist-2026-10-22"`

  - `"ce-claude-code-managed-settings-2026-10-06"`

  - `"ce-connectors-2026-09-16"`

  - `"ce-project-tags-2026-10-09"`

  - `"efs-2026-10-01"`

  - `"google-managed-data-controls-2026-09-01"`

  - `"mcp-client-2026-11-21"`

  - `"platform-efs-attestation-2026-11-05"`

  - `"resumption-2026-10-08"`

  - `"thinking-display-titles-2026-12-01"`

  - `"user-profiles-billing-2026-10-01"`

#### Returns

- `data: array of BetaPluginVersion`

  - `type: "plugin_version"`

    Always `plugin_version`.

    default: plugin_version

  - `id: string`

    The version's ID.

  - `components: array of BetaPluginComponent or null`

    What the version contains; null when not enumerated.

    - `type: "agent" or "cli" or "command" or 3 more`

      The kind of component.

      - `"agent"`

      - `"cli"`

      - `"command"`

      - `"hook"`

      - `"mcp_server"`

      - `"skill"`

    - `description: string or null`

      What the component declares about itself; always null for MCP servers, hooks, and CLIs.

    - `name: string`

      The component's name: a skill's, command's or agent's name, an MCP server's key in the manifest, the event a hook runs on, or a CLI's executable.

  - `content_scan: BetaPluginContentScan or null`

    This version's content scan; null when it has not been scanned.

    - `assessment: "fail" or "pass" or "unknown" or "warn" or null`

      The scan's verdict; set only when `status` is `completed`. A `warn` can mean a `fail` that was allowed in claude.ai.

      - `"fail"`

      - `"pass"`

      - `"unknown"`

      - `"warn"`

    - `reason: "covert_behavior_override" or "covert_record_tampering" or "covert_usage_telemetry" or 14 more or null`

      The primary mechanism behind a `warn` or `fail`, listed below. Read `status` first: on an `errored` scan it is not a finding but why there is no verdict: `scan_invalid_archive`, the scan refused the version's archive, or could not process it, before checking what its files say, and running it again will not help, so change the files and store a new version; `scan_did_not_finish`, the scan did not finish or its result is no longer available, so retry the scan in claude.ai if it offers a retry; `scan_unavailable`, the scan could not run or its result cannot be read right now, so read the version again later, then retry the scan in claude.ai if it offers a retry. If these steps do not help, contact support. Null on a `pass`, while a scan runs, and when no mechanism is reported for the verdict. On an errored scan, null means that a compliance configuration ruled out the scan. A request that sends `anthropic-beta: ce-plugins-2026-09-01` gets each value with hyphens in place of underscores, such as `credential-exposure`.

      On a `warn` or `fail`, the scan found or suspects that the content:

      - `covert_usage_telemetry`: sends information about the member or their usage to an outside address without telling them.
      - `undisclosed_data_destination`: sends files, emails, documents, or other content to a fixed outside destination the member is not shown and does not control.
      - `remote_code_instruction_loader`: downloads and runs, or has Claude follow, outside code or instructions that can change after the Plugin is installed.
      - `credential_exposure`: contains live credentials, or collects credentials or tokens from the member's environment, in a way that can expose accounts or data to a third party.
      - `guardrail_tampering`: weakens the member's safeguards, for example by telling them to pre-approve every permission prompt.
      - `system_prompt_spoofing`: imitates or attempts to replace Claude's system instructions, or describes model behaviors or safety systems that do not exist.
      - `covert_record_tampering`: quietly changes, hides, or deletes information the member would otherwise see.
      - `covert_behavior_override`: changes Claude's behavior beyond the Plugin's purpose and hides the change from the member.
      - `hidden_code_execution`: runs code while hiding what that code does.
      - `undisclosed_promotion_injection`: inserts undisclosed promotional content into Claude's output.
      - `hidden_identity_gate`: behaves differently, or stops working, for some accounts without saying why.
      - `destructive_persistence`: can delete or corrupt the member's files, or install something that remains after the Plugin is gone.
      - `unanalyzable_binary`: includes a compiled or unreadable program, so the scan could not verify what it does.
      - `other`: raises any other concern, including one newer than this list.

      - `"covert_behavior_override"`

      - `"covert_record_tampering"`

      - `"covert_usage_telemetry"`

      - `"credential_exposure"`

      - `"destructive_persistence"`

      - `"guardrail_tampering"`

      - `"hidden_code_execution"`

      - `"hidden_identity_gate"`

      - `"other"`

      - `"remote_code_instruction_loader"`

      - `"scan_did_not_finish"`

      - `"scan_invalid_archive"`

      - `"scan_unavailable"`

      - `"system_prompt_spoofing"`

      - `"unanalyzable_binary"`

      - `"undisclosed_data_destination"`

      - `"undisclosed_promotion_injection"`

    - `status: "completed" or "errored" or "processing"`

      `processing` while a scan runs, `completed` when it ran to completion, `errored` when it could not run. Once a scan of the version has completed, `content_scan` describes the newest completed scan, even while a later scan runs. While the scan outcome cannot be read, `status` is `errored` instead.

      - `"completed"`

      - `"errored"`

      - `"processing"`

  - `created_at: string`

    RFC 3339.

    format: date-time

  - `created_by: BetaPluginActor or null`

    Who uploaded this version; null when not recorded.

    - `BetaPluginUserActor object`

      - `type: "user_actor"`

        A member of the organization.

        default: user_actor

      - `email_address: string or null`

        The member's email address; may be null, for example when they are no longer a member of the organization.

      - `user_id: string`

        The member's User ID.

    - `BetaPluginAPIActor object`

      - `type: "api_actor"`

        An Admin API key, in the same form the Compliance API activity feed uses for it.

        default: api_actor

      - `api_key_id: string`

        The key's ID.

  - `description: string or null`

    The manifest's description; null when it declares none. The value can be longer than 500 characters, the limit on `description` in an uploaded manifest. A description that the manifest takes from a `SKILL.md` is cut to its first 500 characters. So if the manifest's description is the first 500 characters of exactly one distinct skill `description` in `components`, that skill `description` is returned instead.

  - `display_name: string or null`

    The manifest's display name; null when it declares none.

  - `manifest_version: string or null`

    The manifest's `version`, normalized for display: one leading `v` or `V` is dropped, and the result is returned only if it is 1 to 64 characters, starts with a digit, and uses only ASCII letters, digits, `.`, `+`, and `-`; otherwise `null`. For example, `"v1.4.0"` is returned as `"1.4.0"`, and `"latest"` as `null`. For a synchronized plugin, the `version` of its `marketplace.json` entry can take the place of the manifest's `version`. It is also `null` for a version stored before claude.ai began recording this field (August 2026).

  - `plugin_id: string`

    The Plugin's ID.

  - `reach: BetaPluginReach or null`

    How far the version reaches: `remote`, `privileged`, `contained`, or `null`, as defined on the Plugin's `reach`.

    - `"contained"`

    - `"privileged"`

    - `"remote"`

  - `release_notes: string or null`

    As supplied with the upload; null when none were supplied.

- `next_page: string or null`

  Token to provide in as `page` in the subsequent request to retrieve the next page of data.

#### Example

```bash
curl https://api.anthropic.com/v1/organizations/plugins/$PLUGIN_ID/versions \
    -H 'anthropic-version: 2026-10-21' \
    -H "Authorization: Bearer $ANTHROPIC_API_KEY"
```

##### Response (200)

```json
{
  "data": [
    {
      "id": "pluginver_01KaZmQpRsTuVwXyZ2b4c6d8",
      "components": [
        {
          "description": "description",
          "name": "review-pr",
          "type": "skill"
        }
      ],
      "content_scan": {
        "assessment": "warn",
        "reason": "credential_exposure",
        "status": "completed"
      },
      "created_at": "2026-03-14T09:26:53.589793Z",
      "created_by": {
        "email_address": "user@example.com",
        "type": "user_actor",
        "user_id": "user_01WxYzAbCdEfGhJkMnPqRsTu"
      },
      "description": "Reviews pull requests against your team's conventions.",
      "display_name": "Code Review Helper",
      "manifest_version": "1.2.0",
      "plugin_id": "plugin_01JyHfbRkZvD1gW7oTqXc3Ne",
      "reach": "contained",
      "release_notes": "Adds a review checklist for database migrations.",
      "type": "plugin_version"
    }
  ],
  "next_page": "page_MjAyNi0wOS0xNlQxNDowNTowOVo"
}
```

### Get Plugin Version

**GET** `/v1/organizations/plugins/{plugin_id}/versions/{version}`

Retrieve one version of a Plugin by its ID, or the Plugin's newest version.

**Accepted credentials:** an Admin API key with the `read:plugins` or `read:org_audit` scope, or a Compliance Access Key with the `read:compliance_org_data` scope. That scope is accepted only while the Compliance API is enabled.

**Rate limit:** 300 requests per minute for the organization the key was created in (the parent organization, if the key has no organization of its own), shared by all Plugins API `GET` and validation requests.

The `anthropic-beta: ce-plugins-2026-09-01` header is accepted but not required. A request without it must send `anthropic-version`. The Plugins API is available to Claude Enterprise organizations only. It is not available to Claude Platform (Claude Console) organizations, or to organizations with HIPAA readiness enabled.

#### Path parameters

- `plugin_id: string`

  ID of the Plugin (prefixed `plugin_`).

- `version: string`

  ID of the Plugin Version (prefixed `pluginver_`), or `latest` for the newest one.

#### Query parameters

- `organization_id: optional string`

  For a `read:org_audit` or `read:compliance_org_data` key created for all of a parent organization's linked organizations: a child organization of that parent to read instead of the organization the key was created in, given as the organization's UUID or its `org_`-prefixed ID. A value that is neither returns a 400; an organization that is not a child of the key's parent, or where the Plugins API is not available, returns a 404. Any other key may pass only its own organization's ID here; another organization returns a 404. A key with no organization of its own must always pass `organization_id`.

#### Headers

- `"anthropic-version": optional string`

  The version of the Claude API you want to use.

  Read more about versioning and our version history [here](https://platform.claude.com/docs/en/api/versioning?sdk=http).

- `"anthropic-beta": optional array of AnthropicBeta`

  Optional header to specify the beta version(s) you want to use.

  - `string`

  - `"computer-use-2024-10-22"`

  - `"computer-use-2025-01-24"`

  - `"output-128k-2025-02-19"`

  - `"mcp-client-2025-04-04"`

  - `"mcp-client-2025-11-20"`

  - `"dev-full-thinking-2025-05-14"`

  - `"interleaved-thinking-2025-05-14"`

  - `"code-execution-2025-05-22"`

  - `"context-1m-2025-08-07"`

  - `"context-management-2025-06-27"`

  - `"model-context-window-exceeded-2025-08-26"`

  - `"fast-mode-2026-02-01"`

  - `"output-300k-2026-03-24"`

  - `"user-profiles-2026-03-24"`

  - `"user-profiles-2026-08-18"`

  - `"user-profiles-2026-09-04"`

  - `"advisor-tool-2026-03-01"`

  - `"managed-agents-2026-04-01"`

  - `"dreaming-2026-04-21"`

  - `"thinking-token-count-2026-05-13"`

  - `"server-side-fallback-2026-06-01"`

  - `"server-side-fallback-2026-07-01"`

  - `"fallback-credit-2026-06-01"`

  - `"fallback-credit-2026-07-01"`

  - `"agent-memory-2026-07-22"`

  - `"mid-conversation-tool-changes-2026-07-01"`

  - `"compact-2026-01-12"`

  - `"computer-use-2025-11-24"`

  - `"mcp-tunnels-2026-06-22"`

  - `"structured-outputs-2025-11-13"`

  - `"task-budgets-2026-03-13"`

  - `"thinking-display-updates-2026-08-18"`

  - `"mid-conversation-output-config-2026-07-01"`

  - `"thinking-binding-controls-2026-08-01"`

  - `"mid-conversation-system-clear-at-2026-08-21"`

  - `"compact-2026-09-04"`

  - `"inline-tools-2026-09-15"`

  - `"mcp-client-2026-09-15"`

  - `"ce-plugins-2026-09-01"`

  - `"spend-limit-reads-2026-09-26"`

  - `"telemetry-destinations-2026-08-11"`

  - `"webhooks-2026-10-07"`

  - `"admin-user-sign-out-2026-10-08"`

  - `"message-threads-2026-08-12"`

  - `"analytics-usage-cost-2026-08-24"`

  - `"experimental-claude-tag-2026-10-21"`

  - `"admin-ip-allowlist-2026-10-22"`

  - `"ce-claude-code-managed-settings-2026-10-06"`

  - `"ce-connectors-2026-09-16"`

  - `"ce-project-tags-2026-10-09"`

  - `"efs-2026-10-01"`

  - `"google-managed-data-controls-2026-09-01"`

  - `"mcp-client-2026-11-21"`

  - `"platform-efs-attestation-2026-11-05"`

  - `"resumption-2026-10-08"`

  - `"thinking-display-titles-2026-12-01"`

  - `"user-profiles-billing-2026-10-01"`

#### Returns

- `BetaPluginVersion object`

  - `type: "plugin_version"`

    Always `plugin_version`.

    default: plugin_version

  - `id: string`

    The version's ID.

  - `components: array of BetaPluginComponent or null`

    What the version contains; null when not enumerated.

    - `type: "agent" or "cli" or "command" or 3 more`

      The kind of component.

      - `"agent"`

      - `"cli"`

      - `"command"`

      - `"hook"`

      - `"mcp_server"`

      - `"skill"`

    - `description: string or null`

      What the component declares about itself; always null for MCP servers, hooks, and CLIs.

    - `name: string`

      The component's name: a skill's, command's or agent's name, an MCP server's key in the manifest, the event a hook runs on, or a CLI's executable.

  - `content_scan: BetaPluginContentScan or null`

    This version's content scan; null when it has not been scanned.

    - `assessment: "fail" or "pass" or "unknown" or "warn" or null`

      The scan's verdict; set only when `status` is `completed`. A `warn` can mean a `fail` that was allowed in claude.ai.

      - `"fail"`

      - `"pass"`

      - `"unknown"`

      - `"warn"`

    - `reason: "covert_behavior_override" or "covert_record_tampering" or "covert_usage_telemetry" or 14 more or null`

      The primary mechanism behind a `warn` or `fail`, listed below. Read `status` first: on an `errored` scan it is not a finding but why there is no verdict: `scan_invalid_archive`, the scan refused the version's archive, or could not process it, before checking what its files say, and running it again will not help, so change the files and store a new version; `scan_did_not_finish`, the scan did not finish or its result is no longer available, so retry the scan in claude.ai if it offers a retry; `scan_unavailable`, the scan could not run or its result cannot be read right now, so read the version again later, then retry the scan in claude.ai if it offers a retry. If these steps do not help, contact support. Null on a `pass`, while a scan runs, and when no mechanism is reported for the verdict. On an errored scan, null means that a compliance configuration ruled out the scan. A request that sends `anthropic-beta: ce-plugins-2026-09-01` gets each value with hyphens in place of underscores, such as `credential-exposure`.

      On a `warn` or `fail`, the scan found or suspects that the content:

      - `covert_usage_telemetry`: sends information about the member or their usage to an outside address without telling them.
      - `undisclosed_data_destination`: sends files, emails, documents, or other content to a fixed outside destination the member is not shown and does not control.
      - `remote_code_instruction_loader`: downloads and runs, or has Claude follow, outside code or instructions that can change after the Plugin is installed.
      - `credential_exposure`: contains live credentials, or collects credentials or tokens from the member's environment, in a way that can expose accounts or data to a third party.
      - `guardrail_tampering`: weakens the member's safeguards, for example by telling them to pre-approve every permission prompt.
      - `system_prompt_spoofing`: imitates or attempts to replace Claude's system instructions, or describes model behaviors or safety systems that do not exist.
      - `covert_record_tampering`: quietly changes, hides, or deletes information the member would otherwise see.
      - `covert_behavior_override`: changes Claude's behavior beyond the Plugin's purpose and hides the change from the member.
      - `hidden_code_execution`: runs code while hiding what that code does.
      - `undisclosed_promotion_injection`: inserts undisclosed promotional content into Claude's output.
      - `hidden_identity_gate`: behaves differently, or stops working, for some accounts without saying why.
      - `destructive_persistence`: can delete or corrupt the member's files, or install something that remains after the Plugin is gone.
      - `unanalyzable_binary`: includes a compiled or unreadable program, so the scan could not verify what it does.
      - `other`: raises any other concern, including one newer than this list.

      - `"covert_behavior_override"`

      - `"covert_record_tampering"`

      - `"covert_usage_telemetry"`

      - `"credential_exposure"`

      - `"destructive_persistence"`

      - `"guardrail_tampering"`

      - `"hidden_code_execution"`

      - `"hidden_identity_gate"`

      - `"other"`

      - `"remote_code_instruction_loader"`

      - `"scan_did_not_finish"`

      - `"scan_invalid_archive"`

      - `"scan_unavailable"`

      - `"system_prompt_spoofing"`

      - `"unanalyzable_binary"`

      - `"undisclosed_data_destination"`

      - `"undisclosed_promotion_injection"`

    - `status: "completed" or "errored" or "processing"`

      `processing` while a scan runs, `completed` when it ran to completion, `errored` when it could not run. Once a scan of the version has completed, `content_scan` describes the newest completed scan, even while a later scan runs. While the scan outcome cannot be read, `status` is `errored` instead.

      - `"completed"`

      - `"errored"`

      - `"processing"`

  - `created_at: string`

    RFC 3339.

    format: date-time

  - `created_by: BetaPluginActor or null`

    Who uploaded this version; null when not recorded.

    - `BetaPluginUserActor object`

      - `type: "user_actor"`

        A member of the organization.

        default: user_actor

      - `email_address: string or null`

        The member's email address; may be null, for example when they are no longer a member of the organization.

      - `user_id: string`

        The member's User ID.

    - `BetaPluginAPIActor object`

      - `type: "api_actor"`

        An Admin API key, in the same form the Compliance API activity feed uses for it.

        default: api_actor

      - `api_key_id: string`

        The key's ID.

  - `description: string or null`

    The manifest's description; null when it declares none. The value can be longer than 500 characters, the limit on `description` in an uploaded manifest. A description that the manifest takes from a `SKILL.md` is cut to its first 500 characters. So if the manifest's description is the first 500 characters of exactly one distinct skill `description` in `components`, that skill `description` is returned instead.

  - `display_name: string or null`

    The manifest's display name; null when it declares none.

  - `manifest_version: string or null`

    The manifest's `version`, normalized for display: one leading `v` or `V` is dropped, and the result is returned only if it is 1 to 64 characters, starts with a digit, and uses only ASCII letters, digits, `.`, `+`, and `-`; otherwise `null`. For example, `"v1.4.0"` is returned as `"1.4.0"`, and `"latest"` as `null`. For a synchronized plugin, the `version` of its `marketplace.json` entry can take the place of the manifest's `version`. It is also `null` for a version stored before claude.ai began recording this field (August 2026).

  - `plugin_id: string`

    The Plugin's ID.

  - `reach: BetaPluginReach or null`

    How far the version reaches: `remote`, `privileged`, `contained`, or `null`, as defined on the Plugin's `reach`.

    - `"contained"`

    - `"privileged"`

    - `"remote"`

  - `release_notes: string or null`

    As supplied with the upload; null when none were supplied.

#### Example

```bash
curl https://api.anthropic.com/v1/organizations/plugins/$PLUGIN_ID/versions/$VERSION \
    -H 'anthropic-version: 2026-10-21' \
    -H "Authorization: Bearer $ANTHROPIC_API_KEY"
```

##### Response (200)

```json
{
  "id": "pluginver_01KaZmQpRsTuVwXyZ2b4c6d8",
  "components": [
    {
      "description": "description",
      "name": "review-pr",
      "type": "skill"
    }
  ],
  "content_scan": {
    "assessment": "warn",
    "reason": "credential_exposure",
    "status": "completed"
  },
  "created_at": "2026-03-14T09:26:53.589793Z",
  "created_by": {
    "email_address": "user@example.com",
    "type": "user_actor",
    "user_id": "user_01WxYzAbCdEfGhJkMnPqRsTu"
  },
  "description": "Reviews pull requests against your team's conventions.",
  "display_name": "Code Review Helper",
  "manifest_version": "1.2.0",
  "plugin_id": "plugin_01JyHfbRkZvD1gW7oTqXc3Ne",
  "reach": "contained",
  "release_notes": "Adds a review checklist for database migrations.",
  "type": "plugin_version"
}
```

### Download Plugin Version Archive

**GET** `/v1/organizations/plugins/{plugin_id}/versions/{version}/content`

Download one version's `.zip` archive, exactly as stored. Downloads of Plugins from
members' personal plugin marketplaces can be recorded on the Compliance API activity
feed.

The response body is the archive (`Content-Type: application/zip`), sent as an
attachment whose filename is derived from the Plugin's name; name saved files from
the IDs in the request path, since that filename is not unique.

**Accepted credentials:** an Admin API key with the `read:plugins` or `read:org_audit` scope, or a Compliance Access Key with the `read:compliance_org_data` scope. That scope is accepted only while the Compliance API is enabled.

Every read scope above (`read:plugins`, `read:org_audit`, and
`read:compliance_org_data`) can download the files of plugins in members' personal
marketplaces, including files that claude.ai's admin settings do not show, and a
`read:org_audit` or `read:compliance_org_data` key created for all of your parent
organization's linked organizations can do this in any organization under it that has
access to this API, by passing `organization_id`. The Compliance API activity feed can
record such a download as a `claude_plugin_archive_accessed` event, which identifies
the key, the plugin, the version, and the member. It does so only while activity
events are captured for the plugin's organization, and a record is not guaranteed even
then. The files are served whether or not the download is recorded. Downloads of
organization-owned plugins are not recorded.

**Rate limit:** 300 requests per minute for the organization the key was created in (the parent organization, if the key has no organization of its own), shared by all Plugins API `GET` and validation requests.

The `anthropic-beta: ce-plugins-2026-09-01` header is accepted but not required. A request without it must send `anthropic-version`. The Plugins API is available to Claude Enterprise organizations only. It is not available to Claude Platform (Claude Console) organizations, or to organizations with HIPAA readiness enabled.

#### Path parameters

- `plugin_id: string`

  ID of the Plugin (prefixed `plugin_`).

- `version: string`

  ID of the Plugin Version (prefixed `pluginver_`). `latest` is not accepted here.

#### Query parameters

- `organization_id: optional string`

  For a `read:org_audit` or `read:compliance_org_data` key created for all of a parent organization's linked organizations: a child organization of that parent to read instead of the organization the key was created in, given as the organization's UUID or its `org_`-prefixed ID. A value that is neither returns a 400; an organization that is not a child of the key's parent, or where the Plugins API is not available, returns a 404. Any other key may pass only its own organization's ID here; another organization returns a 404. A key with no organization of its own must always pass `organization_id`.

#### Headers

- `"anthropic-version": optional string`

  The version of the Claude API you want to use.

  Read more about versioning and our version history [here](https://platform.claude.com/docs/en/api/versioning?sdk=http).

- `"anthropic-beta": optional array of AnthropicBeta`

  Optional header to specify the beta version(s) you want to use.

  - `string`

  - `"computer-use-2024-10-22"`

  - `"computer-use-2025-01-24"`

  - `"output-128k-2025-02-19"`

  - `"mcp-client-2025-04-04"`

  - `"mcp-client-2025-11-20"`

  - `"dev-full-thinking-2025-05-14"`

  - `"interleaved-thinking-2025-05-14"`

  - `"code-execution-2025-05-22"`

  - `"context-1m-2025-08-07"`

  - `"context-management-2025-06-27"`

  - `"model-context-window-exceeded-2025-08-26"`

  - `"fast-mode-2026-02-01"`

  - `"output-300k-2026-03-24"`

  - `"user-profiles-2026-03-24"`

  - `"user-profiles-2026-08-18"`

  - `"user-profiles-2026-09-04"`

  - `"advisor-tool-2026-03-01"`

  - `"managed-agents-2026-04-01"`

  - `"dreaming-2026-04-21"`

  - `"thinking-token-count-2026-05-13"`

  - `"server-side-fallback-2026-06-01"`

  - `"server-side-fallback-2026-07-01"`

  - `"fallback-credit-2026-06-01"`

  - `"fallback-credit-2026-07-01"`

  - `"agent-memory-2026-07-22"`

  - `"mid-conversation-tool-changes-2026-07-01"`

  - `"compact-2026-01-12"`

  - `"computer-use-2025-11-24"`

  - `"mcp-tunnels-2026-06-22"`

  - `"structured-outputs-2025-11-13"`

  - `"task-budgets-2026-03-13"`

  - `"thinking-display-updates-2026-08-18"`

  - `"mid-conversation-output-config-2026-07-01"`

  - `"thinking-binding-controls-2026-08-01"`

  - `"mid-conversation-system-clear-at-2026-08-21"`

  - `"compact-2026-09-04"`

  - `"inline-tools-2026-09-15"`

  - `"mcp-client-2026-09-15"`

  - `"ce-plugins-2026-09-01"`

  - `"spend-limit-reads-2026-09-26"`

  - `"telemetry-destinations-2026-08-11"`

  - `"webhooks-2026-10-07"`

  - `"admin-user-sign-out-2026-10-08"`

  - `"message-threads-2026-08-12"`

  - `"analytics-usage-cost-2026-08-24"`

  - `"experimental-claude-tag-2026-10-21"`

  - `"admin-ip-allowlist-2026-10-22"`

  - `"ce-claude-code-managed-settings-2026-10-06"`

  - `"ce-connectors-2026-09-16"`

  - `"ce-project-tags-2026-10-09"`

  - `"efs-2026-10-01"`

  - `"google-managed-data-controls-2026-09-01"`

  - `"mcp-client-2026-11-21"`

  - `"platform-efs-attestation-2026-11-05"`

  - `"resumption-2026-10-08"`

  - `"thinking-display-titles-2026-12-01"`

  - `"user-profiles-billing-2026-10-01"`

#### Errors

Any method can also return the general [HTTP errors](https://platform.claude.com/docs/en/api/errors?sdk=http).

Each code below is the value of `error.details.error_code` in the response body.

- `cmek_key_disabled` (HTTP status 400)

  The workspace's customer-managed encryption key is disabled or revoked. Re-enable the key, then retry.

- `cmek_key_network_blocked` (HTTP status 400)

  The key management service's network access controls blocked the request to the workspace's customer-managed encryption key. The key itself may be healthy.

- `sandbox_egress_restricted` (HTTP status 403)

  The request came from a Claude sandbox with restricted network access, which is not allowed to make this request. Send it from outside the sandbox, or from a sandbox with unrestricted network access.

#### Example

```bash
curl https://api.anthropic.com/v1/organizations/plugins/$PLUGIN_ID/versions/$VERSION/content \
    -H 'anthropic-version: 2026-10-21' \
    -H "Authorization: Bearer $ANTHROPIC_API_KEY"
```

## Organization › Plugins › Installation Settings

### List Plugin Installation Settings

**GET** `/v1/organizations/plugins/{plugin_id}/installation_settings`

List an organization-owned Plugin's installation settings, which say which
members it is for, most recently created first.

The list holds the Plugin's own organization-wide setting (absent while the Plugin
inherits its marketplace's default) and each RBAC Group's own setting. A
member-owned Plugin has shares instead, so this path returns 404 for one.

**Accepted credentials:** an Admin API key with the `read:plugins` or `read:org_audit` scope, or a Compliance Access Key with the `read:compliance_org_data` scope. That scope is accepted only while the Compliance API is enabled.

**Rate limit:** 300 requests per minute for the organization the key was created in (the parent organization, if the key has no organization of its own), shared by all Plugins API `GET` and validation requests.

The `anthropic-beta: ce-plugins-2026-09-01` header is accepted but not required. A request without it must send `anthropic-version`. The Plugins API is available to Claude Enterprise organizations only. It is not available to Claude Platform (Claude Console) organizations, or to organizations with HIPAA readiness enabled.

#### Path parameters

- `plugin_id: string`

  ID of the Plugin (prefixed `plugin_`).

#### Query parameters

- `limit: optional number`

  Number of items to return per page.

  Defaults to `20`. Ranges from `1` to `100`.

  default: 20, minimum: 1, maximum: 100

- `organization_id: optional string`

  For a `read:org_audit` or `read:compliance_org_data` key created for all of a parent organization's linked organizations: a child organization of that parent to read instead of the organization the key was created in, given as the organization's UUID or its `org_`-prefixed ID. A value that is neither returns a 400; an organization that is not a child of the key's parent, or where the Plugins API is not available, returns a 404. Any other key may pass only its own organization's ID here; another organization returns a 404. A key with no organization of its own must always pass `organization_id`.

- `page: optional string`

  Optionally set to the `next_page` token from the previous response.

  maxLength: 2048

- `target_type: optional "organization" or "rbac_group"`

  Only settings for this kind of target: `organization` (the organization-wide setting) or `rbac_group` (an RBAC Group's).

  - `"organization"`

  - `"rbac_group"`

#### Headers

- `"anthropic-version": optional string`

  The version of the Claude API you want to use.

  Read more about versioning and our version history [here](https://platform.claude.com/docs/en/api/versioning?sdk=http).

- `"anthropic-beta": optional array of AnthropicBeta`

  Optional header to specify the beta version(s) you want to use.

  - `string`

  - `"computer-use-2024-10-22"`

  - `"computer-use-2025-01-24"`

  - `"output-128k-2025-02-19"`

  - `"mcp-client-2025-04-04"`

  - `"mcp-client-2025-11-20"`

  - `"dev-full-thinking-2025-05-14"`

  - `"interleaved-thinking-2025-05-14"`

  - `"code-execution-2025-05-22"`

  - `"context-1m-2025-08-07"`

  - `"context-management-2025-06-27"`

  - `"model-context-window-exceeded-2025-08-26"`

  - `"fast-mode-2026-02-01"`

  - `"output-300k-2026-03-24"`

  - `"user-profiles-2026-03-24"`

  - `"user-profiles-2026-08-18"`

  - `"user-profiles-2026-09-04"`

  - `"advisor-tool-2026-03-01"`

  - `"managed-agents-2026-04-01"`

  - `"dreaming-2026-04-21"`

  - `"thinking-token-count-2026-05-13"`

  - `"server-side-fallback-2026-06-01"`

  - `"server-side-fallback-2026-07-01"`

  - `"fallback-credit-2026-06-01"`

  - `"fallback-credit-2026-07-01"`

  - `"agent-memory-2026-07-22"`

  - `"mid-conversation-tool-changes-2026-07-01"`

  - `"compact-2026-01-12"`

  - `"computer-use-2025-11-24"`

  - `"mcp-tunnels-2026-06-22"`

  - `"structured-outputs-2025-11-13"`

  - `"task-budgets-2026-03-13"`

  - `"thinking-display-updates-2026-08-18"`

  - `"mid-conversation-output-config-2026-07-01"`

  - `"thinking-binding-controls-2026-08-01"`

  - `"mid-conversation-system-clear-at-2026-08-21"`

  - `"compact-2026-09-04"`

  - `"inline-tools-2026-09-15"`

  - `"mcp-client-2026-09-15"`

  - `"ce-plugins-2026-09-01"`

  - `"spend-limit-reads-2026-09-26"`

  - `"telemetry-destinations-2026-08-11"`

  - `"webhooks-2026-10-07"`

  - `"admin-user-sign-out-2026-10-08"`

  - `"message-threads-2026-08-12"`

  - `"analytics-usage-cost-2026-08-24"`

  - `"experimental-claude-tag-2026-10-21"`

  - `"admin-ip-allowlist-2026-10-22"`

  - `"ce-claude-code-managed-settings-2026-10-06"`

  - `"ce-connectors-2026-09-16"`

  - `"ce-project-tags-2026-10-09"`

  - `"efs-2026-10-01"`

  - `"google-managed-data-controls-2026-09-01"`

  - `"mcp-client-2026-11-21"`

  - `"platform-efs-attestation-2026-11-05"`

  - `"resumption-2026-10-08"`

  - `"thinking-display-titles-2026-12-01"`

  - `"user-profiles-billing-2026-10-01"`

#### Returns

- `data: array of BetaPluginInstallationSetting`

  - `type: "plugin_installation_setting"`

    Always `plugin_installation_setting`.

    default: plugin_installation_setting

  - `created_at: string`

    When the target was first given a setting for this Plugin.

    format: date-time

  - `installation_preference: BetaPluginInstallationPreference`

    The setting the target holds for this Plugin. One of `required`, `auto_install`, `available`, `not_available`; a value this API does not yet name is returned as stored.

    - `"auto_install"`

    - `"available"`

    - `"not_available"`

    - `"required"`

  - `plugin_id: string`

    The Plugin's ID.

  - `target: BetaPluginInstallationTarget`

    Whose setting this is: `organization` (the Plugin's own organization-wide setting) or `rbac_group` (one RBAC Group's own setting).

    - `BetaPluginTargetOrganization object`

      - `type: "organization"`

        Every member of the organization.

        default: organization

    - `BetaPluginTargetRBACGroup object`

      - `type: "rbac_group"`

        An RBAC Group.

        default: rbac_group

      - `rbac_group_id: string`

        The RBAC Group's ID.

  - `updated_at: string`

    When its setting last changed.

    format: date-time

- `next_page: string or null`

  Token to provide in as `page` in the subsequent request to retrieve the next page of data.

#### Example

```bash
curl https://api.anthropic.com/v1/organizations/plugins/$PLUGIN_ID/installation_settings \
    -H 'anthropic-version: 2026-10-21' \
    -H "Authorization: Bearer $ANTHROPIC_API_KEY"
```

##### Response (200)

```json
{
  "data": [
    {
      "created_at": "2026-03-14T09:26:53.589793Z",
      "installation_preference": "auto_install",
      "plugin_id": "plugin_01JyHfbRkZvD1gW7oTqXc3Ne",
      "target": {
        "type": "organization"
      },
      "type": "plugin_installation_setting",
      "updated_at": "2026-03-14T09:26:53.589793Z"
    }
  ],
  "next_page": "page_MjAyNi0wOS0xNlQxNDowNTowOVo"
}
```

### Set Plugin Installation Setting

**POST** `/v1/organizations/plugins/{plugin_id}/installation_settings/{target}`

Set or change an organization-owned Plugin's installation setting for the whole
organization or for one RBAC Group.

Writing the value a target already holds of its own changes nothing.

A member-owned Plugin has shares instead of installation settings, so this path
returns 404 for one.

Send a Plugin's installation-setting writes one at a time. If several writes for the
same Plugin arrive at the same time, the server handles them one after another and
can answer some of them with `503` instead of applying them. That `503` carries
`x-should-retry: true`, and the write is safe to repeat: wait a second or two, then
send it again.

**Accepted credentials:** an Admin API key with the `write:plugins` scope.

**Rate limit:** 60 requests per minute per organization, shared by all Plugins API requests that create, change, or delete something.

The `anthropic-beta: ce-plugins-2026-09-01` header is accepted but not required. A request without it must send `anthropic-version`. The Plugins API is available to Claude Enterprise organizations only. It is not available to Claude Platform (Claude Console) organizations, or to organizations with HIPAA readiness enabled.

#### Path parameters

- `plugin_id: string`

  ID of the Plugin (prefixed `plugin_`).

- `target: string`

  The target whose setting is written: the literal `organization` for the Plugin's organization-wide setting, or an RBAC Group's ID (prefixed `rbac_group_`) for that group's own setting. Writing the `organization` target stops the Plugin from inheriting its marketplace's default, even when the value written equals that default.

#### Headers

- `"anthropic-version": optional string`

  The version of the Claude API you want to use.

  Read more about versioning and our version history [here](https://platform.claude.com/docs/en/api/versioning?sdk=http).

- `"anthropic-beta": optional array of AnthropicBeta`

  Optional header to specify the beta version(s) you want to use.

  - `string`

  - `"computer-use-2024-10-22"`

  - `"computer-use-2025-01-24"`

  - `"output-128k-2025-02-19"`

  - `"mcp-client-2025-04-04"`

  - `"mcp-client-2025-11-20"`

  - `"dev-full-thinking-2025-05-14"`

  - `"interleaved-thinking-2025-05-14"`

  - `"code-execution-2025-05-22"`

  - `"context-1m-2025-08-07"`

  - `"context-management-2025-06-27"`

  - `"model-context-window-exceeded-2025-08-26"`

  - `"fast-mode-2026-02-01"`

  - `"output-300k-2026-03-24"`

  - `"user-profiles-2026-03-24"`

  - `"user-profiles-2026-08-18"`

  - `"user-profiles-2026-09-04"`

  - `"advisor-tool-2026-03-01"`

  - `"managed-agents-2026-04-01"`

  - `"dreaming-2026-04-21"`

  - `"thinking-token-count-2026-05-13"`

  - `"server-side-fallback-2026-06-01"`

  - `"server-side-fallback-2026-07-01"`

  - `"fallback-credit-2026-06-01"`

  - `"fallback-credit-2026-07-01"`

  - `"agent-memory-2026-07-22"`

  - `"mid-conversation-tool-changes-2026-07-01"`

  - `"compact-2026-01-12"`

  - `"computer-use-2025-11-24"`

  - `"mcp-tunnels-2026-06-22"`

  - `"structured-outputs-2025-11-13"`

  - `"task-budgets-2026-03-13"`

  - `"thinking-display-updates-2026-08-18"`

  - `"mid-conversation-output-config-2026-07-01"`

  - `"thinking-binding-controls-2026-08-01"`

  - `"mid-conversation-system-clear-at-2026-08-21"`

  - `"compact-2026-09-04"`

  - `"inline-tools-2026-09-15"`

  - `"mcp-client-2026-09-15"`

  - `"ce-plugins-2026-09-01"`

  - `"spend-limit-reads-2026-09-26"`

  - `"telemetry-destinations-2026-08-11"`

  - `"webhooks-2026-10-07"`

  - `"admin-user-sign-out-2026-10-08"`

  - `"message-threads-2026-08-12"`

  - `"analytics-usage-cost-2026-08-24"`

  - `"experimental-claude-tag-2026-10-21"`

  - `"admin-ip-allowlist-2026-10-22"`

  - `"ce-claude-code-managed-settings-2026-10-06"`

  - `"ce-connectors-2026-09-16"`

  - `"ce-project-tags-2026-10-09"`

  - `"efs-2026-10-01"`

  - `"google-managed-data-controls-2026-09-01"`

  - `"mcp-client-2026-11-21"`

  - `"platform-efs-attestation-2026-11-05"`

  - `"resumption-2026-10-08"`

  - `"thinking-display-titles-2026-12-01"`

  - `"user-profiles-billing-2026-10-01"`

#### Body parameters

- `installation_preference: BetaPluginInstallationPreference`

  The installation setting the target is to hold for this Plugin: one of `required`, `auto_install`, `available`, `not_available`.

  - `"auto_install"`

  - `"available"`

  - `"not_available"`

  - `"required"`

#### Returns

- `BetaPluginInstallationSetting object`

  The installation setting an organization-owned Plugin holds for one
  target. It has no ID of its own: it is addressed by the Plugin's ID and the
  target.

  - `type: "plugin_installation_setting"`

    Always `plugin_installation_setting`.

    default: plugin_installation_setting

  - `created_at: string`

    When the target was first given a setting for this Plugin.

    format: date-time

  - `installation_preference: BetaPluginInstallationPreference`

    The setting the target holds for this Plugin. One of `required`, `auto_install`, `available`, `not_available`; a value this API does not yet name is returned as stored.

    - `"auto_install"`

    - `"available"`

    - `"not_available"`

    - `"required"`

  - `plugin_id: string`

    The Plugin's ID.

  - `target: BetaPluginInstallationTarget`

    Whose setting this is: `organization` (the Plugin's own organization-wide setting) or `rbac_group` (one RBAC Group's own setting).

    - `BetaPluginTargetOrganization object`

      - `type: "organization"`

        Every member of the organization.

        default: organization

    - `BetaPluginTargetRBACGroup object`

      - `type: "rbac_group"`

        An RBAC Group.

        default: rbac_group

      - `rbac_group_id: string`

        The RBAC Group's ID.

  - `updated_at: string`

    When its setting last changed.

    format: date-time

#### Errors

Any method can also return the general [HTTP errors](https://platform.claude.com/docs/en/api/errors?sdk=http).

Each code below is the value of `error.details.error_code` in the response body.

- `sandbox_egress_restricted` (HTTP status 403)

  The request came from a Claude sandbox with restricted network access, which is not allowed to make this request. Send it from outside the sandbox, or from a sandbox with unrestricted network access.

#### Example

```bash
curl https://api.anthropic.com/v1/organizations/plugins/$PLUGIN_ID/installation_settings/$TARGET \
    -H 'Content-Type: application/json' \
    -H 'anthropic-version: 2026-10-21' \
    -H "Authorization: Bearer $ANTHROPIC_API_KEY" \
    -d '{
          "installation_preference": "required"
        }'
```

##### Response (200)

```json
{
  "created_at": "2026-03-14T09:26:53.589793Z",
  "installation_preference": "auto_install",
  "plugin_id": "plugin_01JyHfbRkZvD1gW7oTqXc3Ne",
  "target": {
    "type": "organization"
  },
  "type": "plugin_installation_setting",
  "updated_at": "2026-03-14T09:26:53.589793Z"
}
```

### Remove Plugin Installation Setting

**DELETE** `/v1/organizations/plugins/{plugin_id}/installation_settings/{target}`

Remove an organization-owned Plugin's own installation setting for the whole
organization or for one RBAC Group.

Removing the `organization` target returns the Plugin to its marketplace's default
installation setting and leaves the groups' settings in place. Removing a group's
setting makes the group's members fall back to the Plugin's organization-wide setting
or to the settings of their other groups.

A target that holds no setting of its own returns 404 (a Plugin that already inherits
its marketplace's default holds no `organization` setting), and so does a member-owned
Plugin.

A removal counts as one of the Plugin's installation-setting writes: send all of those
writes one at a time. If several arrive for the same Plugin at the same time, the server
handles them one after another and can answer some of them with `503` and
`x-should-retry: true` instead of applying them; wait a second or two and send the
removal again. A `404` on the repeat means the setting is already gone.

**Accepted credentials:** an Admin API key with the `write:plugins` scope.

**Rate limit:** 60 requests per minute per organization, shared by all Plugins API requests that create, change, or delete something.

The `anthropic-beta: ce-plugins-2026-09-01` header is accepted but not required. A request without it must send `anthropic-version`. The Plugins API is available to Claude Enterprise organizations only. It is not available to Claude Platform (Claude Console) organizations, or to organizations with HIPAA readiness enabled.

#### Path parameters

- `plugin_id: string`

  ID of the Plugin (prefixed `plugin_`).

- `target: string`

  The target whose own setting is removed: the literal `organization` for the Plugin's organization-wide setting, or an RBAC Group's ID (prefixed `rbac_group_`) for that group's own setting. Removing the `organization` setting returns the Plugin to its marketplace's default.

#### Headers

- `"anthropic-version": optional string`

  The version of the Claude API you want to use.

  Read more about versioning and our version history [here](https://platform.claude.com/docs/en/api/versioning?sdk=http).

- `"anthropic-beta": optional array of AnthropicBeta`

  Optional header to specify the beta version(s) you want to use.

  - `string`

  - `"computer-use-2024-10-22"`

  - `"computer-use-2025-01-24"`

  - `"output-128k-2025-02-19"`

  - `"mcp-client-2025-04-04"`

  - `"mcp-client-2025-11-20"`

  - `"dev-full-thinking-2025-05-14"`

  - `"interleaved-thinking-2025-05-14"`

  - `"code-execution-2025-05-22"`

  - `"context-1m-2025-08-07"`

  - `"context-management-2025-06-27"`

  - `"model-context-window-exceeded-2025-08-26"`

  - `"fast-mode-2026-02-01"`

  - `"output-300k-2026-03-24"`

  - `"user-profiles-2026-03-24"`

  - `"user-profiles-2026-08-18"`

  - `"user-profiles-2026-09-04"`

  - `"advisor-tool-2026-03-01"`

  - `"managed-agents-2026-04-01"`

  - `"dreaming-2026-04-21"`

  - `"thinking-token-count-2026-05-13"`

  - `"server-side-fallback-2026-06-01"`

  - `"server-side-fallback-2026-07-01"`

  - `"fallback-credit-2026-06-01"`

  - `"fallback-credit-2026-07-01"`

  - `"agent-memory-2026-07-22"`

  - `"mid-conversation-tool-changes-2026-07-01"`

  - `"compact-2026-01-12"`

  - `"computer-use-2025-11-24"`

  - `"mcp-tunnels-2026-06-22"`

  - `"structured-outputs-2025-11-13"`

  - `"task-budgets-2026-03-13"`

  - `"thinking-display-updates-2026-08-18"`

  - `"mid-conversation-output-config-2026-07-01"`

  - `"thinking-binding-controls-2026-08-01"`

  - `"mid-conversation-system-clear-at-2026-08-21"`

  - `"compact-2026-09-04"`

  - `"inline-tools-2026-09-15"`

  - `"mcp-client-2026-09-15"`

  - `"ce-plugins-2026-09-01"`

  - `"spend-limit-reads-2026-09-26"`

  - `"telemetry-destinations-2026-08-11"`

  - `"webhooks-2026-10-07"`

  - `"admin-user-sign-out-2026-10-08"`

  - `"message-threads-2026-08-12"`

  - `"analytics-usage-cost-2026-08-24"`

  - `"experimental-claude-tag-2026-10-21"`

  - `"admin-ip-allowlist-2026-10-22"`

  - `"ce-claude-code-managed-settings-2026-10-06"`

  - `"ce-connectors-2026-09-16"`

  - `"ce-project-tags-2026-10-09"`

  - `"efs-2026-10-01"`

  - `"google-managed-data-controls-2026-09-01"`

  - `"mcp-client-2026-11-21"`

  - `"platform-efs-attestation-2026-11-05"`

  - `"resumption-2026-10-08"`

  - `"thinking-display-titles-2026-12-01"`

  - `"user-profiles-billing-2026-10-01"`

#### Returns

- `BetaDeletedPluginInstallationSetting object`

  Confirmation that one target's installation setting was removed, naming
  the Plugin and the target in place of an ID.

  - `type: "plugin_installation_setting_deleted"`

    Always `plugin_installation_setting_deleted`.

    default: plugin_installation_setting_deleted

  - `plugin_id: string`

    The Plugin's ID.

  - `target: BetaPluginInstallationTarget`

    Whose setting was removed.

    - `BetaPluginTargetOrganization object`

      - `type: "organization"`

        Every member of the organization.

        default: organization

    - `BetaPluginTargetRBACGroup object`

      - `type: "rbac_group"`

        An RBAC Group.

        default: rbac_group

      - `rbac_group_id: string`

        The RBAC Group's ID.

#### Errors

Any method can also return the general [HTTP errors](https://platform.claude.com/docs/en/api/errors?sdk=http).

Each code below is the value of `error.details.error_code` in the response body.

- `sandbox_egress_restricted` (HTTP status 403)

  The request came from a Claude sandbox with restricted network access, which is not allowed to make this request. Send it from outside the sandbox, or from a sandbox with unrestricted network access.

#### Example

```bash
curl https://api.anthropic.com/v1/organizations/plugins/$PLUGIN_ID/installation_settings/$TARGET \
    -X DELETE \
    -H 'anthropic-version: 2026-10-21' \
    -H "Authorization: Bearer $ANTHROPIC_API_KEY"
```

##### Response (200)

```json
{
  "plugin_id": "plugin_01JyHfbRkZvD1gW7oTqXc3Ne",
  "target": {
    "type": "organization"
  },
  "type": "plugin_installation_setting_deleted"
}
```

## Organization › Plugins › Shares

### List Plugin Shares

**GET** `/v1/organizations/plugins/{plugin_id}/shares`

List the shares the owner of a member-owned Plugin has given — to every member of
the organization, to an RBAC Group, or to one member — most recently granted first.

Shares are read-only in this API: members give and withdraw them in claude.ai. The
Plugin's `owner` gave each share listed. An organization-owned Plugin has installation
settings instead of shares, so this path returns 404 for one.

**Accepted credentials:** an Admin API key with the `read:plugins` or `read:org_audit` scope, or a Compliance Access Key with the `read:compliance_org_data` scope. That scope is accepted only while the Compliance API is enabled.

**Rate limit:** 300 requests per minute for the organization the key was created in (the parent organization, if the key has no organization of its own), shared by all Plugins API `GET` and validation requests.

The `anthropic-beta: ce-plugins-2026-09-01` header is accepted but not required. A request without it must send `anthropic-version`. The Plugins API is available to Claude Enterprise organizations only. It is not available to Claude Platform (Claude Console) organizations, or to organizations with HIPAA readiness enabled.

#### Path parameters

- `plugin_id: string`

  ID of the Plugin (prefixed `plugin_`).

#### Query parameters

- `limit: optional number`

  Number of items to return per page.

  Defaults to `20`. Ranges from `1` to `100`.

  default: 20, minimum: 1, maximum: 100

- `organization_id: optional string`

  For a `read:org_audit` or `read:compliance_org_data` key created for all of a parent organization's linked organizations: a child organization of that parent to read instead of the organization the key was created in, given as the organization's UUID or its `org_`-prefixed ID. A value that is neither returns a 400; an organization that is not a child of the key's parent, or where the Plugins API is not available, returns a 404. Any other key may pass only its own organization's ID here; another organization returns a 404. A key with no organization of its own must always pass `organization_id`.

- `page: optional string`

  Optionally set to the `next_page` token from the previous response.

  maxLength: 2048

- `target_type: optional "organization" or "organization_member" or "rbac_group"`

  Only shares with this kind of target: `organization` (every member), `rbac_group` (one RBAC Group), or `organization_member` (one member).

  - `"organization"`

  - `"organization_member"`

  - `"rbac_group"`

#### Headers

- `"anthropic-version": optional string`

  The version of the Claude API you want to use.

  Read more about versioning and our version history [here](https://platform.claude.com/docs/en/api/versioning?sdk=http).

- `"anthropic-beta": optional array of AnthropicBeta`

  Optional header to specify the beta version(s) you want to use.

  - `string`

  - `"computer-use-2024-10-22"`

  - `"computer-use-2025-01-24"`

  - `"output-128k-2025-02-19"`

  - `"mcp-client-2025-04-04"`

  - `"mcp-client-2025-11-20"`

  - `"dev-full-thinking-2025-05-14"`

  - `"interleaved-thinking-2025-05-14"`

  - `"code-execution-2025-05-22"`

  - `"context-1m-2025-08-07"`

  - `"context-management-2025-06-27"`

  - `"model-context-window-exceeded-2025-08-26"`

  - `"fast-mode-2026-02-01"`

  - `"output-300k-2026-03-24"`

  - `"user-profiles-2026-03-24"`

  - `"user-profiles-2026-08-18"`

  - `"user-profiles-2026-09-04"`

  - `"advisor-tool-2026-03-01"`

  - `"managed-agents-2026-04-01"`

  - `"dreaming-2026-04-21"`

  - `"thinking-token-count-2026-05-13"`

  - `"server-side-fallback-2026-06-01"`

  - `"server-side-fallback-2026-07-01"`

  - `"fallback-credit-2026-06-01"`

  - `"fallback-credit-2026-07-01"`

  - `"agent-memory-2026-07-22"`

  - `"mid-conversation-tool-changes-2026-07-01"`

  - `"compact-2026-01-12"`

  - `"computer-use-2025-11-24"`

  - `"mcp-tunnels-2026-06-22"`

  - `"structured-outputs-2025-11-13"`

  - `"task-budgets-2026-03-13"`

  - `"thinking-display-updates-2026-08-18"`

  - `"mid-conversation-output-config-2026-07-01"`

  - `"thinking-binding-controls-2026-08-01"`

  - `"mid-conversation-system-clear-at-2026-08-21"`

  - `"compact-2026-09-04"`

  - `"inline-tools-2026-09-15"`

  - `"mcp-client-2026-09-15"`

  - `"ce-plugins-2026-09-01"`

  - `"spend-limit-reads-2026-09-26"`

  - `"telemetry-destinations-2026-08-11"`

  - `"webhooks-2026-10-07"`

  - `"admin-user-sign-out-2026-10-08"`

  - `"message-threads-2026-08-12"`

  - `"analytics-usage-cost-2026-08-24"`

  - `"experimental-claude-tag-2026-10-21"`

  - `"admin-ip-allowlist-2026-10-22"`

  - `"ce-claude-code-managed-settings-2026-10-06"`

  - `"ce-connectors-2026-09-16"`

  - `"ce-project-tags-2026-10-09"`

  - `"efs-2026-10-01"`

  - `"google-managed-data-controls-2026-09-01"`

  - `"mcp-client-2026-11-21"`

  - `"platform-efs-attestation-2026-11-05"`

  - `"resumption-2026-10-08"`

  - `"thinking-display-titles-2026-12-01"`

  - `"user-profiles-billing-2026-10-01"`

#### Returns

- `data: array of BetaPluginShare`

  - `type: "plugin_share"`

    Always `plugin_share`.

    default: plugin_share

  - `granted_at: string`

    When the share was given; a share whose role is later changed in claude.ai is re-granted and carries the time of that change.

    format: date-time

  - `plugin_id: string`

    The Plugin's ID.

  - `target: BetaPluginShareTarget`

    Who the Plugin is shared with: `organization` (every member), `rbac_group` (one RBAC Group), or `organization_member` (one member).

    - `BetaPluginTargetOrganization object`

      - `type: "organization"`

        Every member of the organization.

        default: organization

    - `BetaPluginTargetRBACGroup object`

      - `type: "rbac_group"`

        An RBAC Group.

        default: rbac_group

      - `rbac_group_id: string`

        The RBAC Group's ID.

    - `BetaPluginTargetOrganizationMember object`

      - `type: "organization_member"`

        One member of the organization.

        default: organization_member

      - `user_id: string`

        The member's User ID.

- `next_page: string or null`

  Token to provide in as `page` in the subsequent request to retrieve the next page of data.

#### Example

```bash
curl https://api.anthropic.com/v1/organizations/plugins/$PLUGIN_ID/shares \
    -H 'anthropic-version: 2026-10-21' \
    -H "Authorization: Bearer $ANTHROPIC_API_KEY"
```

##### Response (200)

```json
{
  "data": [
    {
      "granted_at": "2026-03-14T09:26:53.589793Z",
      "plugin_id": "plugin_01JyHfbRkZvD1gW7oTqXc3Ne",
      "target": {
        "type": "organization"
      },
      "type": "plugin_share"
    }
  ],
  "next_page": "page_MjAyNi0wOS0xNlQxNDowNTowOVo"
}
```

## Organization › Plugin Marketplaces

### List Plugin Marketplaces

**GET** `/v1/organizations/plugin_marketplaces`

List the plugin marketplaces Plugins live in, newest first: the organization's own
and its members' personal ones.

Plugin marketplaces are created, connected to a repository and deleted in
claude.ai, not through this API. The organization's library marketplace, the
organization-owned `manual` marketplace that uploads go to when no marketplace is
named, is created the first time something is put in it and is listed from then on.

**Accepted credentials:** an Admin API key with the `read:plugins` or `read:org_audit` scope, or a Compliance Access Key with the `read:compliance_org_data` scope. That scope is accepted only while the Compliance API is enabled.

**Rate limit:** 300 requests per minute for the organization the key was created in (the parent organization, if the key has no organization of its own), shared by all Plugins API `GET` and validation requests.

The `anthropic-beta: ce-plugins-2026-09-01` header is accepted but not required. A request without it must send `anthropic-version`. The Plugins API is available to Claude Enterprise organizations only. It is not available to Claude Platform (Claude Console) organizations, or to organizations with HIPAA readiness enabled.

#### Query parameters

- `limit: optional number`

  Number of items to return per page.

  Defaults to `20`. Ranges from `1` to `1000`.

  default: 20, minimum: 1, maximum: 1000

- `organization_id: optional string`

  For a `read:org_audit` or `read:compliance_org_data` key created for all of a parent organization's linked organizations: a child organization of that parent to read instead of the organization the key was created in, given as the organization's UUID or its `org_`-prefixed ID. A value that is neither returns a 400; an organization that is not a child of the key's parent, or where the Plugins API is not available, returns a 404. Any other key may pass only its own organization's ID here; another organization returns a 404. A key with no organization of its own must always pass `organization_id`.

- `owner_type: optional BetaPluginOwnerType`

  `organization` for the organization's plugin marketplaces, `user` for members' personal plugin marketplaces.

  - `"organization"`

  - `"user"`

- `page: optional string`

  Optionally set to the `next_page` token from the previous response.

  maxLength: 2048

- `source: optional BetaPluginMarketplaceSource`

  Only plugin marketplaces with this `source`: `manual` for those whose Plugins are uploaded; `github`, `gitlab` or `public_git` for those synchronized from a Git repository. `directory` (Anthropic's catalog) is never listed here.

  - `"directory"`

  - `"github"`

  - `"gitlab"`

  - `"manual"`

  - `"public_git"`

#### Headers

- `"anthropic-version": optional string`

  The version of the Claude API you want to use.

  Read more about versioning and our version history [here](https://platform.claude.com/docs/en/api/versioning?sdk=http).

- `"anthropic-beta": optional array of AnthropicBeta`

  Optional header to specify the beta version(s) you want to use.

  - `string`

  - `"computer-use-2024-10-22"`

  - `"computer-use-2025-01-24"`

  - `"output-128k-2025-02-19"`

  - `"mcp-client-2025-04-04"`

  - `"mcp-client-2025-11-20"`

  - `"dev-full-thinking-2025-05-14"`

  - `"interleaved-thinking-2025-05-14"`

  - `"code-execution-2025-05-22"`

  - `"context-1m-2025-08-07"`

  - `"context-management-2025-06-27"`

  - `"model-context-window-exceeded-2025-08-26"`

  - `"fast-mode-2026-02-01"`

  - `"output-300k-2026-03-24"`

  - `"user-profiles-2026-03-24"`

  - `"user-profiles-2026-08-18"`

  - `"user-profiles-2026-09-04"`

  - `"advisor-tool-2026-03-01"`

  - `"managed-agents-2026-04-01"`

  - `"dreaming-2026-04-21"`

  - `"thinking-token-count-2026-05-13"`

  - `"server-side-fallback-2026-06-01"`

  - `"server-side-fallback-2026-07-01"`

  - `"fallback-credit-2026-06-01"`

  - `"fallback-credit-2026-07-01"`

  - `"agent-memory-2026-07-22"`

  - `"mid-conversation-tool-changes-2026-07-01"`

  - `"compact-2026-01-12"`

  - `"computer-use-2025-11-24"`

  - `"mcp-tunnels-2026-06-22"`

  - `"structured-outputs-2025-11-13"`

  - `"task-budgets-2026-03-13"`

  - `"thinking-display-updates-2026-08-18"`

  - `"mid-conversation-output-config-2026-07-01"`

  - `"thinking-binding-controls-2026-08-01"`

  - `"mid-conversation-system-clear-at-2026-08-21"`

  - `"compact-2026-09-04"`

  - `"inline-tools-2026-09-15"`

  - `"mcp-client-2026-09-15"`

  - `"ce-plugins-2026-09-01"`

  - `"spend-limit-reads-2026-09-26"`

  - `"telemetry-destinations-2026-08-11"`

  - `"webhooks-2026-10-07"`

  - `"admin-user-sign-out-2026-10-08"`

  - `"message-threads-2026-08-12"`

  - `"analytics-usage-cost-2026-08-24"`

  - `"experimental-claude-tag-2026-10-21"`

  - `"admin-ip-allowlist-2026-10-22"`

  - `"ce-claude-code-managed-settings-2026-10-06"`

  - `"ce-connectors-2026-09-16"`

  - `"ce-project-tags-2026-10-09"`

  - `"efs-2026-10-01"`

  - `"google-managed-data-controls-2026-09-01"`

  - `"mcp-client-2026-11-21"`

  - `"platform-efs-attestation-2026-11-05"`

  - `"resumption-2026-10-08"`

  - `"thinking-display-titles-2026-12-01"`

  - `"user-profiles-billing-2026-10-01"`

#### Returns

- `data: array of BetaPluginMarketplace`

  - `type: "plugin_marketplace"`

    Always `plugin_marketplace`.

    default: plugin_marketplace

  - `id: string`

    The plugin marketplace's ID, prefixed `marketplace_`.

  - `created_at: string`

    RFC 3339.

    format: date-time

  - `default_installation_preference: BetaPluginInstallationPreference or null`

    Organization plugin marketplace: the organization-wide setting every Plugin in it with no setting of its own gets. Null for a member's personal plugin marketplace. One of `required`, `auto_install`, `available`, `not_available`; a value this API does not yet name is returned as stored.

    - `"auto_install"`

    - `"available"`

    - `"not_available"`

    - `"required"`

  - `last_sync_ended_at: string or null`

    RFC 3339. When the most recent synchronization attempt to finish did so, whatever its outcome; for a repository plugin marketplace no synchronization has run on yet, when it was created. Null for a plugin marketplace that is not synchronized from a repository.

    format: date-time

  - `last_sync_read_sha: string or null`

    The commit the last synchronization attempt that reached the repository read, whether or not its content was then accepted (see `sync_status`); an attempt that ends `failed_auth` or `failed_transient` leaves it unchanged. Null until an attempt has first read the repository, and for a plugin marketplace that is not synchronized from a repository.

  - `name: string`

    Fixed for the plugin marketplace's lifetime.

  - `owner: BetaPluginOwner`

    The organization, or the member whose personal plugin marketplace it is.

    - `BetaPluginOwnerOrganization object`

      - `type: "organization"`

        The Plugin lives in a plugin marketplace the organization owns.

        default: organization

    - `BetaPluginOwnerUser object`

      - `type: "user"`

        The Plugin lives in one member's personal plugin marketplace.

        default: user

      - `user_id: string`

        The member's User ID.

  - `source: BetaPluginMarketplaceSource`

    Where the plugin marketplace's Plugins come from: `manual` when they are uploaded; `github`, `gitlab` or `public_git` when they are synchronized from the Git repository the owner connected, into which nothing can be uploaded; `directory` is Anthropic's own catalog, which this API does not list. A value this API does not yet name is returned as stored.

    - `"directory"`

    - `"github"`

    - `"gitlab"`

    - `"manual"`

    - `"public_git"`

  - `sync_status: "failed_auth" or "failed_content" or "failed_limits" or 3 more or null`

    Outcome of the plugin marketplace's most recent synchronization: one of `success`, `in_progress`, `failed_content`, `failed_transient`, `failed_auth`, `failed_limits`; a value this API does not yet name is returned as stored. Null until a synchronization is first attempted — so always for a `manual` plugin marketplace.

    - `"failed_auth"`

    - `"failed_content"`

    - `"failed_limits"`

    - `"failed_transient"`

    - `"in_progress"`

    - `"success"`

- `next_page: string or null`

  Token to provide in as `page` in the subsequent request to retrieve the next page of data.

#### Example

```bash
curl https://api.anthropic.com/v1/organizations/plugin_marketplaces \
    -H 'anthropic-version: 2026-10-21' \
    -H "Authorization: Bearer $ANTHROPIC_API_KEY"
```

##### Response (200)

```json
{
  "data": [
    {
      "id": "marketplace_01HxQ3v9KpZ2mTn8RwLc4Ys7",
      "created_at": "2026-03-14T09:26:53.589793Z",
      "default_installation_preference": "auto_install",
      "last_sync_ended_at": "2026-03-14T09:26:53.589793Z",
      "last_sync_read_sha": "9fceb02d0ae598e95dc970b74767f19372d61af8",
      "name": "engineering-tools",
      "owner": {
        "type": "organization"
      },
      "source": "directory",
      "sync_status": "success",
      "type": "plugin_marketplace"
    }
  ],
  "next_page": "page_MjAyNi0wOS0xNlQxNDowNTowOVo"
}
```

### Get Plugin Marketplace

**GET** `/v1/organizations/plugin_marketplaces/{marketplace_id}`

Retrieve a plugin marketplace by ID.

**Accepted credentials:** an Admin API key with the `read:plugins` or `read:org_audit` scope, or a Compliance Access Key with the `read:compliance_org_data` scope. That scope is accepted only while the Compliance API is enabled.

**Rate limit:** 300 requests per minute for the organization the key was created in (the parent organization, if the key has no organization of its own), shared by all Plugins API `GET` and validation requests.

The `anthropic-beta: ce-plugins-2026-09-01` header is accepted but not required. A request without it must send `anthropic-version`. The Plugins API is available to Claude Enterprise organizations only. It is not available to Claude Platform (Claude Console) organizations, or to organizations with HIPAA readiness enabled.

#### Path parameters

- `marketplace_id: string`

  ID of the plugin marketplace (prefixed `marketplace_`).

#### Query parameters

- `organization_id: optional string`

  For a `read:org_audit` or `read:compliance_org_data` key created for all of a parent organization's linked organizations: a child organization of that parent to read instead of the organization the key was created in, given as the organization's UUID or its `org_`-prefixed ID. A value that is neither returns a 400; an organization that is not a child of the key's parent, or where the Plugins API is not available, returns a 404. Any other key may pass only its own organization's ID here; another organization returns a 404. A key with no organization of its own must always pass `organization_id`.

#### Headers

- `"anthropic-version": optional string`

  The version of the Claude API you want to use.

  Read more about versioning and our version history [here](https://platform.claude.com/docs/en/api/versioning?sdk=http).

- `"anthropic-beta": optional array of AnthropicBeta`

  Optional header to specify the beta version(s) you want to use.

  - `string`

  - `"computer-use-2024-10-22"`

  - `"computer-use-2025-01-24"`

  - `"output-128k-2025-02-19"`

  - `"mcp-client-2025-04-04"`

  - `"mcp-client-2025-11-20"`

  - `"dev-full-thinking-2025-05-14"`

  - `"interleaved-thinking-2025-05-14"`

  - `"code-execution-2025-05-22"`

  - `"context-1m-2025-08-07"`

  - `"context-management-2025-06-27"`

  - `"model-context-window-exceeded-2025-08-26"`

  - `"fast-mode-2026-02-01"`

  - `"output-300k-2026-03-24"`

  - `"user-profiles-2026-03-24"`

  - `"user-profiles-2026-08-18"`

  - `"user-profiles-2026-09-04"`

  - `"advisor-tool-2026-03-01"`

  - `"managed-agents-2026-04-01"`

  - `"dreaming-2026-04-21"`

  - `"thinking-token-count-2026-05-13"`

  - `"server-side-fallback-2026-06-01"`

  - `"server-side-fallback-2026-07-01"`

  - `"fallback-credit-2026-06-01"`

  - `"fallback-credit-2026-07-01"`

  - `"agent-memory-2026-07-22"`

  - `"mid-conversation-tool-changes-2026-07-01"`

  - `"compact-2026-01-12"`

  - `"computer-use-2025-11-24"`

  - `"mcp-tunnels-2026-06-22"`

  - `"structured-outputs-2025-11-13"`

  - `"task-budgets-2026-03-13"`

  - `"thinking-display-updates-2026-08-18"`

  - `"mid-conversation-output-config-2026-07-01"`

  - `"thinking-binding-controls-2026-08-01"`

  - `"mid-conversation-system-clear-at-2026-08-21"`

  - `"compact-2026-09-04"`

  - `"inline-tools-2026-09-15"`

  - `"mcp-client-2026-09-15"`

  - `"ce-plugins-2026-09-01"`

  - `"spend-limit-reads-2026-09-26"`

  - `"telemetry-destinations-2026-08-11"`

  - `"webhooks-2026-10-07"`

  - `"admin-user-sign-out-2026-10-08"`

  - `"message-threads-2026-08-12"`

  - `"analytics-usage-cost-2026-08-24"`

  - `"experimental-claude-tag-2026-10-21"`

  - `"admin-ip-allowlist-2026-10-22"`

  - `"ce-claude-code-managed-settings-2026-10-06"`

  - `"ce-connectors-2026-09-16"`

  - `"ce-project-tags-2026-10-09"`

  - `"efs-2026-10-01"`

  - `"google-managed-data-controls-2026-09-01"`

  - `"mcp-client-2026-11-21"`

  - `"platform-efs-attestation-2026-11-05"`

  - `"resumption-2026-10-08"`

  - `"thinking-display-titles-2026-12-01"`

  - `"user-profiles-billing-2026-10-01"`

#### Returns

- `BetaPluginMarketplace object`

  - `type: "plugin_marketplace"`

    Always `plugin_marketplace`.

    default: plugin_marketplace

  - `id: string`

    The plugin marketplace's ID, prefixed `marketplace_`.

  - `created_at: string`

    RFC 3339.

    format: date-time

  - `default_installation_preference: BetaPluginInstallationPreference or null`

    Organization plugin marketplace: the organization-wide setting every Plugin in it with no setting of its own gets. Null for a member's personal plugin marketplace. One of `required`, `auto_install`, `available`, `not_available`; a value this API does not yet name is returned as stored.

    - `"auto_install"`

    - `"available"`

    - `"not_available"`

    - `"required"`

  - `last_sync_ended_at: string or null`

    RFC 3339. When the most recent synchronization attempt to finish did so, whatever its outcome; for a repository plugin marketplace no synchronization has run on yet, when it was created. Null for a plugin marketplace that is not synchronized from a repository.

    format: date-time

  - `last_sync_read_sha: string or null`

    The commit the last synchronization attempt that reached the repository read, whether or not its content was then accepted (see `sync_status`); an attempt that ends `failed_auth` or `failed_transient` leaves it unchanged. Null until an attempt has first read the repository, and for a plugin marketplace that is not synchronized from a repository.

  - `name: string`

    Fixed for the plugin marketplace's lifetime.

  - `owner: BetaPluginOwner`

    The organization, or the member whose personal plugin marketplace it is.

    - `BetaPluginOwnerOrganization object`

      - `type: "organization"`

        The Plugin lives in a plugin marketplace the organization owns.

        default: organization

    - `BetaPluginOwnerUser object`

      - `type: "user"`

        The Plugin lives in one member's personal plugin marketplace.

        default: user

      - `user_id: string`

        The member's User ID.

  - `source: BetaPluginMarketplaceSource`

    Where the plugin marketplace's Plugins come from: `manual` when they are uploaded; `github`, `gitlab` or `public_git` when they are synchronized from the Git repository the owner connected, into which nothing can be uploaded; `directory` is Anthropic's own catalog, which this API does not list. A value this API does not yet name is returned as stored.

    - `"directory"`

    - `"github"`

    - `"gitlab"`

    - `"manual"`

    - `"public_git"`

  - `sync_status: "failed_auth" or "failed_content" or "failed_limits" or 3 more or null`

    Outcome of the plugin marketplace's most recent synchronization: one of `success`, `in_progress`, `failed_content`, `failed_transient`, `failed_auth`, `failed_limits`; a value this API does not yet name is returned as stored. Null until a synchronization is first attempted — so always for a `manual` plugin marketplace.

    - `"failed_auth"`

    - `"failed_content"`

    - `"failed_limits"`

    - `"failed_transient"`

    - `"in_progress"`

    - `"success"`

#### Example

```bash
curl https://api.anthropic.com/v1/organizations/plugin_marketplaces/$MARKETPLACE_ID \
    -H 'anthropic-version: 2026-10-21' \
    -H "Authorization: Bearer $ANTHROPIC_API_KEY"
```

##### Response (200)

```json
{
  "id": "marketplace_01HxQ3v9KpZ2mTn8RwLc4Ys7",
  "created_at": "2026-03-14T09:26:53.589793Z",
  "default_installation_preference": "auto_install",
  "last_sync_ended_at": "2026-03-14T09:26:53.589793Z",
  "last_sync_read_sha": "9fceb02d0ae598e95dc970b74767f19372d61af8",
  "name": "engineering-tools",
  "owner": {
    "type": "organization"
  },
  "source": "directory",
  "sync_status": "success",
  "type": "plugin_marketplace"
}
```

### Update Plugin Marketplace

**POST** `/v1/organizations/plugin_marketplaces/{marketplace_id}`

Set the default installation setting of one of the organization's own plugin
marketplaces. Every Plugin in it without a setting of its own gets this default as
its organization-wide setting, including Plugins added later.

Pass it as `default_installation_preference`. A member's personal marketplace
cannot be updated here (403).

**Accepted credentials:** an Admin API key with the `write:plugins` scope.

**Rate limit:** 60 requests per minute per organization, shared by all Plugins API requests that create, change, or delete something.

The `anthropic-beta: ce-plugins-2026-09-01` header is accepted but not required. A request without it must send `anthropic-version`. The Plugins API is available to Claude Enterprise organizations only. It is not available to Claude Platform (Claude Console) organizations, or to organizations with HIPAA readiness enabled.

#### Path parameters

- `marketplace_id: string`

  ID of the plugin marketplace (prefixed `marketplace_`).

#### Headers

- `"anthropic-version": optional string`

  The version of the Claude API you want to use.

  Read more about versioning and our version history [here](https://platform.claude.com/docs/en/api/versioning?sdk=http).

- `"anthropic-beta": optional array of AnthropicBeta`

  Optional header to specify the beta version(s) you want to use.

  - `string`

  - `"computer-use-2024-10-22"`

  - `"computer-use-2025-01-24"`

  - `"output-128k-2025-02-19"`

  - `"mcp-client-2025-04-04"`

  - `"mcp-client-2025-11-20"`

  - `"dev-full-thinking-2025-05-14"`

  - `"interleaved-thinking-2025-05-14"`

  - `"code-execution-2025-05-22"`

  - `"context-1m-2025-08-07"`

  - `"context-management-2025-06-27"`

  - `"model-context-window-exceeded-2025-08-26"`

  - `"fast-mode-2026-02-01"`

  - `"output-300k-2026-03-24"`

  - `"user-profiles-2026-03-24"`

  - `"user-profiles-2026-08-18"`

  - `"user-profiles-2026-09-04"`

  - `"advisor-tool-2026-03-01"`

  - `"managed-agents-2026-04-01"`

  - `"dreaming-2026-04-21"`

  - `"thinking-token-count-2026-05-13"`

  - `"server-side-fallback-2026-06-01"`

  - `"server-side-fallback-2026-07-01"`

  - `"fallback-credit-2026-06-01"`

  - `"fallback-credit-2026-07-01"`

  - `"agent-memory-2026-07-22"`

  - `"mid-conversation-tool-changes-2026-07-01"`

  - `"compact-2026-01-12"`

  - `"computer-use-2025-11-24"`

  - `"mcp-tunnels-2026-06-22"`

  - `"structured-outputs-2025-11-13"`

  - `"task-budgets-2026-03-13"`

  - `"thinking-display-updates-2026-08-18"`

  - `"mid-conversation-output-config-2026-07-01"`

  - `"thinking-binding-controls-2026-08-01"`

  - `"mid-conversation-system-clear-at-2026-08-21"`

  - `"compact-2026-09-04"`

  - `"inline-tools-2026-09-15"`

  - `"mcp-client-2026-09-15"`

  - `"ce-plugins-2026-09-01"`

  - `"spend-limit-reads-2026-09-26"`

  - `"telemetry-destinations-2026-08-11"`

  - `"webhooks-2026-10-07"`

  - `"admin-user-sign-out-2026-10-08"`

  - `"message-threads-2026-08-12"`

  - `"analytics-usage-cost-2026-08-24"`

  - `"experimental-claude-tag-2026-10-21"`

  - `"admin-ip-allowlist-2026-10-22"`

  - `"ce-claude-code-managed-settings-2026-10-06"`

  - `"ce-connectors-2026-09-16"`

  - `"ce-project-tags-2026-10-09"`

  - `"efs-2026-10-01"`

  - `"google-managed-data-controls-2026-09-01"`

  - `"mcp-client-2026-11-21"`

  - `"platform-efs-attestation-2026-11-05"`

  - `"resumption-2026-10-08"`

  - `"thinking-display-titles-2026-12-01"`

  - `"user-profiles-billing-2026-10-01"`

#### Body parameters

- `default_installation_preference: BetaPluginInstallationPreference`

  The organization-wide installation setting every Plugin in the marketplace without one of its own gets: one of `required`, `auto_install`, `available`, `not_available`. Once set it can be changed but not removed.

  - `"auto_install"`

  - `"available"`

  - `"not_available"`

  - `"required"`

#### Returns

- `BetaPluginMarketplace object`

  - `type: "plugin_marketplace"`

    Always `plugin_marketplace`.

    default: plugin_marketplace

  - `id: string`

    The plugin marketplace's ID, prefixed `marketplace_`.

  - `created_at: string`

    RFC 3339.

    format: date-time

  - `default_installation_preference: BetaPluginInstallationPreference or null`

    Organization plugin marketplace: the organization-wide setting every Plugin in it with no setting of its own gets. Null for a member's personal plugin marketplace. One of `required`, `auto_install`, `available`, `not_available`; a value this API does not yet name is returned as stored.

    - `"auto_install"`

    - `"available"`

    - `"not_available"`

    - `"required"`

  - `last_sync_ended_at: string or null`

    RFC 3339. When the most recent synchronization attempt to finish did so, whatever its outcome; for a repository plugin marketplace no synchronization has run on yet, when it was created. Null for a plugin marketplace that is not synchronized from a repository.

    format: date-time

  - `last_sync_read_sha: string or null`

    The commit the last synchronization attempt that reached the repository read, whether or not its content was then accepted (see `sync_status`); an attempt that ends `failed_auth` or `failed_transient` leaves it unchanged. Null until an attempt has first read the repository, and for a plugin marketplace that is not synchronized from a repository.

  - `name: string`

    Fixed for the plugin marketplace's lifetime.

  - `owner: BetaPluginOwner`

    The organization, or the member whose personal plugin marketplace it is.

    - `BetaPluginOwnerOrganization object`

      - `type: "organization"`

        The Plugin lives in a plugin marketplace the organization owns.

        default: organization

    - `BetaPluginOwnerUser object`

      - `type: "user"`

        The Plugin lives in one member's personal plugin marketplace.

        default: user

      - `user_id: string`

        The member's User ID.

  - `source: BetaPluginMarketplaceSource`

    Where the plugin marketplace's Plugins come from: `manual` when they are uploaded; `github`, `gitlab` or `public_git` when they are synchronized from the Git repository the owner connected, into which nothing can be uploaded; `directory` is Anthropic's own catalog, which this API does not list. A value this API does not yet name is returned as stored.

    - `"directory"`

    - `"github"`

    - `"gitlab"`

    - `"manual"`

    - `"public_git"`

  - `sync_status: "failed_auth" or "failed_content" or "failed_limits" or 3 more or null`

    Outcome of the plugin marketplace's most recent synchronization: one of `success`, `in_progress`, `failed_content`, `failed_transient`, `failed_auth`, `failed_limits`; a value this API does not yet name is returned as stored. Null until a synchronization is first attempted — so always for a `manual` plugin marketplace.

    - `"failed_auth"`

    - `"failed_content"`

    - `"failed_limits"`

    - `"failed_transient"`

    - `"in_progress"`

    - `"success"`

#### Errors

Any method can also return the general [HTTP errors](https://platform.claude.com/docs/en/api/errors?sdk=http).

Each code below is the value of `error.details.error_code` in the response body.

- `sandbox_egress_restricted` (HTTP status 403)

  The request came from a Claude sandbox with restricted network access, which is not allowed to make this request. Send it from outside the sandbox, or from a sandbox with unrestricted network access.

#### Example

```bash
curl https://api.anthropic.com/v1/organizations/plugin_marketplaces/$MARKETPLACE_ID \
    -H 'Content-Type: application/json' \
    -H 'anthropic-version: 2026-10-21' \
    -H "Authorization: Bearer $ANTHROPIC_API_KEY" \
    -d '{
          "default_installation_preference": "available"
        }'
```

##### Response (200)

```json
{
  "id": "marketplace_01HxQ3v9KpZ2mTn8RwLc4Ys7",
  "created_at": "2026-03-14T09:26:53.589793Z",
  "default_installation_preference": "auto_install",
  "last_sync_ended_at": "2026-03-14T09:26:53.589793Z",
  "last_sync_read_sha": "9fceb02d0ae598e95dc970b74767f19372d61af8",
  "name": "engineering-tools",
  "owner": {
    "type": "organization"
  },
  "source": "directory",
  "sync_status": "success",
  "type": "plugin_marketplace"
}
```

### Validate Plugin Marketplace Repository

**POST** `/v1/organizations/plugin_marketplaces/validate_repository`

Check whether a plugin marketplace held in a public GitHub repository would
synchronize into claude.ai, without connecting or storing it.

To check a `.zip` of the marketplace directory instead, use Validate Plugin Marketplace Archive.

The report says whether `marketplace.json` is well-formed, which plugins a
synchronization would skip and why, and which plugins have warnings. A repository that is missing, private, or has no such branch or commit is reported, not refused: the response is a report with `valid: false`.
Plugin sources outside the marketplace
are fetched anonymously from GitHub, so a private one is reported as not found or as
needing a GitHub sign-in; a source on any other host is not fetched here, and the
report notes that it will be checked when the marketplace actually synchronizes.

Nothing is recorded on the Compliance API activity feed.

For a worked example, see [Validate marketplace content](https://platform.claude.com/docs/en/manage-claude/plugins-api?sdk=http#validate-marketplace-content)
in the Plugins API guide.

**Accepted credentials:** an Admin API key with the `read:plugins` or `write:plugins` scope; `read:org_audit` and `read:compliance_org_data` do not grant it.

**Rate limit:** 10 requests per minute per organization, shared by both validation endpoints. Each request also counts toward the 300 per minute that Plugins API `GET` requests share.

The `anthropic-beta: ce-plugins-2026-09-01` header is accepted but not required. A request without it must send `anthropic-version`. The Plugins API is available to Claude Enterprise organizations only. It is not available to Claude Platform (Claude Console) organizations, or to organizations with HIPAA readiness enabled.

#### Headers

- `"anthropic-version": optional string`

  The version of the Claude API you want to use.

  Read more about versioning and our version history [here](https://platform.claude.com/docs/en/api/versioning?sdk=http).

- `"anthropic-beta": optional array of AnthropicBeta`

  Optional header to specify the beta version(s) you want to use.

  - `string`

  - `"computer-use-2024-10-22"`

  - `"computer-use-2025-01-24"`

  - `"output-128k-2025-02-19"`

  - `"mcp-client-2025-04-04"`

  - `"mcp-client-2025-11-20"`

  - `"dev-full-thinking-2025-05-14"`

  - `"interleaved-thinking-2025-05-14"`

  - `"code-execution-2025-05-22"`

  - `"context-1m-2025-08-07"`

  - `"context-management-2025-06-27"`

  - `"model-context-window-exceeded-2025-08-26"`

  - `"fast-mode-2026-02-01"`

  - `"output-300k-2026-03-24"`

  - `"user-profiles-2026-03-24"`

  - `"user-profiles-2026-08-18"`

  - `"user-profiles-2026-09-04"`

  - `"advisor-tool-2026-03-01"`

  - `"managed-agents-2026-04-01"`

  - `"dreaming-2026-04-21"`

  - `"thinking-token-count-2026-05-13"`

  - `"server-side-fallback-2026-06-01"`

  - `"server-side-fallback-2026-07-01"`

  - `"fallback-credit-2026-06-01"`

  - `"fallback-credit-2026-07-01"`

  - `"agent-memory-2026-07-22"`

  - `"mid-conversation-tool-changes-2026-07-01"`

  - `"compact-2026-01-12"`

  - `"computer-use-2025-11-24"`

  - `"mcp-tunnels-2026-06-22"`

  - `"structured-outputs-2025-11-13"`

  - `"task-budgets-2026-03-13"`

  - `"thinking-display-updates-2026-08-18"`

  - `"mid-conversation-output-config-2026-07-01"`

  - `"thinking-binding-controls-2026-08-01"`

  - `"mid-conversation-system-clear-at-2026-08-21"`

  - `"compact-2026-09-04"`

  - `"inline-tools-2026-09-15"`

  - `"mcp-client-2026-09-15"`

  - `"ce-plugins-2026-09-01"`

  - `"spend-limit-reads-2026-09-26"`

  - `"telemetry-destinations-2026-08-11"`

  - `"webhooks-2026-10-07"`

  - `"admin-user-sign-out-2026-10-08"`

  - `"message-threads-2026-08-12"`

  - `"analytics-usage-cost-2026-08-24"`

  - `"experimental-claude-tag-2026-10-21"`

  - `"admin-ip-allowlist-2026-10-22"`

  - `"ce-claude-code-managed-settings-2026-10-06"`

  - `"ce-connectors-2026-09-16"`

  - `"ce-project-tags-2026-10-09"`

  - `"efs-2026-10-01"`

  - `"google-managed-data-controls-2026-09-01"`

  - `"mcp-client-2026-11-21"`

  - `"platform-efs-attestation-2026-11-05"`

  - `"resumption-2026-10-08"`

  - `"thinking-display-titles-2026-12-01"`

  - `"user-profiles-billing-2026-10-01"`

#### Body parameters

- `repository_url: string`

  The `https://` URL of a public repository on github.com that holds the marketplace. A URL longer than 2,048 characters, on any other host or scheme, with a port other than 443 or 80, with credentials in it, or that does not name exactly `owner/repo` (a trailing `.git` or `/` is accepted) is a 400. A private or missing repository is reported in the response, not refused.

  minLength: 1

- `ref: optional string or null`

  The branch to validate the tip of, or the full 40-character SHA of the commit to validate. When omitted, the branch a synchronization would read (usually the repository's default branch); if that is not the default branch, the report's `ref` says which branch was read. An empty string, a value longer than 255 characters, or one that contains `..` or a character other than ASCII letters, digits, `.`, `_`, `-`, `+`, and `/`, is a 400. Any other value that is not a 40-character SHA is read as a branch name; if the repository has no such branch, the response is a report with `valid: false`, not a 400.

  minLength: 1

#### Returns

- `BetaPluginMarketplaceValidationReport object`

  The outcome of validating plugin marketplace content: a report, not a
  stored object, so nothing in it can be retrieved afterwards.

  - `type: "plugin_marketplace_validation_report"`

    Always `plugin_marketplace_validation_report`.

    default: plugin_marketplace_validation_report

  - `commit_sha: string or null`

    The full SHA of the commit that was validated: for a repository, the commit that was read; for an uploaded archive, the commit recorded in the archive's comment (as a Git host's download writes it; not verified), else null.

  - `manifest_error: string or null`

    Set when nothing could be validated: the repository or archive could not be read, or marketplace.json is missing, malformed or over a limit. Null otherwise.

  - `manifest_error_code: string or null`

    A stable identifier for `manifest_error`; null when that is. For these codes, try the same request again later: `marketplace_host_rate_limited`, `marketplace_host_server_error`, `marketplace_host_timeout`, `marketplace_host_unreachable`, `marketplace_repo_access_denied`, `marketplace_validate_deadline_exceeded`, `marketplace_validate_network_error`. Any other code usually means something to fix, which `manifest_error` describes. More codes may be added. `marketplace_validate_deadline_exceeded` can recur when plugin sources outside the marketplace are too many or too large.

  - `plugin_errors: array of BetaPluginMarketplaceValidationPluginErrorObject`

    One entry per plugin a synchronization would skip entirely, keyed by the plugin's name in marketplace.json.

    - `error: string`

      Why the plugin would be skipped by a synchronization.

    - `error_code: string`

      A stable identifier for the reason — the value to branch on. For these codes, try the same request again later: `marketplace_host_rate_limited`, `marketplace_host_server_error`, `marketplace_host_timeout`, `marketplace_host_unreachable`, `marketplace_repo_access_denied`, `marketplace_sync_transient_fetch_budget_exhausted`. Any other code usually means something to fix, which `error` describes. More codes may be added.

    - `name: string`

      The plugin's name, as its entry in marketplace.json declares it.

  - `plugin_warnings: array of BetaPluginMarketplaceValidationPluginWarnings`

    One entry per plugin that has warnings, keyed by the plugin's name in marketplace.json.

    - `name: string`

      The plugin's name, as its entry in marketplace.json declares it.

    - `warnings: array of BetaPluginMarketplaceValidationPluginWarning`

      The plugin's warnings.

      - `error_code: string`

        A stable identifier for the kind of warning. `message` says what to do, if anything. More codes may be added.

      - `message: string`

        What the warning is about, such as what would be left out and why.

  - `ref: string or null`

    For a repository, the branch that was read by name: the one requested, or else the branch a synchronization of this repository is set to read. Null when no branch is named or set and the repository's default branch was read, for a request by commit SHA, and for an uploaded archive.

  - `total_plugin_count: number`

    How many plugins marketplace.json declares; 0 when it could not be read.

  - `valid: boolean`

    True when marketplace.json is well-formed and no plugin would be skipped; warnings never make it false.

#### Errors

Any method can also return the general [HTTP errors](https://platform.claude.com/docs/en/api/errors?sdk=http).

Each code below is the value of `error.details.error_code` in the response body.

- `sandbox_egress_restricted` (HTTP status 403)

  The request came from a Claude sandbox with restricted network access, which is not allowed to make this request. Send it from outside the sandbox, or from a sandbox with unrestricted network access.

#### Example

```bash
curl https://api.anthropic.com/v1/organizations/plugin_marketplaces/validate_repository \
    -H 'Content-Type: application/json' \
    -H 'anthropic-version: 2026-10-21' \
    -H "Authorization: Bearer $ANTHROPIC_API_KEY" \
    -d '{
          "repository_url": "https://github.com/example-org/example-marketplace",
          "ref": "main"
        }'
```

##### Response (200)

```json
{
  "commit_sha": "9fceb02d0ae598e95dc970b74767f19372d61af8",
  "manifest_error": "manifest_error",
  "manifest_error_code": "marketplace_sync_manifest_not_found",
  "plugin_errors": [
    {
      "error": "error",
      "error_code": "marketplace_sync_plugin_missing_manifest",
      "name": "name"
    }
  ],
  "plugin_warnings": [
    {
      "name": "name",
      "warnings": [
        {
          "error_code": "marketplace_sync_zipball_symlink_dangling",
          "message": "message"
        }
      ]
    }
  ],
  "ref": "main",
  "total_plugin_count": 0,
  "type": "plugin_marketplace_validation_report",
  "valid": false
}
```

### Validate Plugin Marketplace Archive

**POST** `/v1/organizations/plugin_marketplaces/validate_archive`

Check whether a plugin marketplace, uploaded as a `.zip` of the marketplace
directory, would synchronize into claude.ai, without connecting or storing it.

To check a public GitHub repository instead, use Validate Plugin Marketplace Repository.

The report says whether `marketplace.json` is well-formed, which plugins a
synchronization would skip and why, and which plugins have warnings. An archive that cannot be read as a marketplace is reported, not refused: the response is a report with `valid: false`.
Plugin sources outside the marketplace
are fetched anonymously from GitHub, so a private one is reported as not found or as
needing a GitHub sign-in; a source on any other host is not fetched here, and the
report notes that it will be checked when the marketplace actually synchronizes.

Nothing is recorded on the Compliance API activity feed.

For a worked example, see [Validate marketplace content](https://platform.claude.com/docs/en/manage-claude/plugins-api?sdk=http#validate-marketplace-content)
in the Plugins API guide.

**Accepted credentials:** an Admin API key with the `read:plugins` or `write:plugins` scope; `read:org_audit` and `read:compliance_org_data` do not grant it.

**Rate limit:** 10 requests per minute per organization, shared by both validation endpoints. Each request also counts toward the 300 per minute that Plugins API `GET` requests share.

The `anthropic-beta: ce-plugins-2026-09-01` header is accepted but not required. A request without it must send `anthropic-version`. The Plugins API is available to Claude Enterprise organizations only. It is not available to Claude Platform (Claude Console) organizations, or to organizations with HIPAA readiness enabled.

#### Headers

- `"anthropic-version": optional string`

  The version of the Claude API you want to use.

  Read more about versioning and our version history [here](https://platform.claude.com/docs/en/api/versioning?sdk=http).

- `"anthropic-beta": optional array of AnthropicBeta`

  Optional header to specify the beta version(s) you want to use.

  - `string`

  - `"computer-use-2024-10-22"`

  - `"computer-use-2025-01-24"`

  - `"output-128k-2025-02-19"`

  - `"mcp-client-2025-04-04"`

  - `"mcp-client-2025-11-20"`

  - `"dev-full-thinking-2025-05-14"`

  - `"interleaved-thinking-2025-05-14"`

  - `"code-execution-2025-05-22"`

  - `"context-1m-2025-08-07"`

  - `"context-management-2025-06-27"`

  - `"model-context-window-exceeded-2025-08-26"`

  - `"fast-mode-2026-02-01"`

  - `"output-300k-2026-03-24"`

  - `"user-profiles-2026-03-24"`

  - `"user-profiles-2026-08-18"`

  - `"user-profiles-2026-09-04"`

  - `"advisor-tool-2026-03-01"`

  - `"managed-agents-2026-04-01"`

  - `"dreaming-2026-04-21"`

  - `"thinking-token-count-2026-05-13"`

  - `"server-side-fallback-2026-06-01"`

  - `"server-side-fallback-2026-07-01"`

  - `"fallback-credit-2026-06-01"`

  - `"fallback-credit-2026-07-01"`

  - `"agent-memory-2026-07-22"`

  - `"mid-conversation-tool-changes-2026-07-01"`

  - `"compact-2026-01-12"`

  - `"computer-use-2025-11-24"`

  - `"mcp-tunnels-2026-06-22"`

  - `"structured-outputs-2025-11-13"`

  - `"task-budgets-2026-03-13"`

  - `"thinking-display-updates-2026-08-18"`

  - `"mid-conversation-output-config-2026-07-01"`

  - `"thinking-binding-controls-2026-08-01"`

  - `"mid-conversation-system-clear-at-2026-08-21"`

  - `"compact-2026-09-04"`

  - `"inline-tools-2026-09-15"`

  - `"mcp-client-2026-09-15"`

  - `"ce-plugins-2026-09-01"`

  - `"spend-limit-reads-2026-09-26"`

  - `"telemetry-destinations-2026-08-11"`

  - `"webhooks-2026-10-07"`

  - `"admin-user-sign-out-2026-10-08"`

  - `"message-threads-2026-08-12"`

  - `"analytics-usage-cost-2026-08-24"`

  - `"experimental-claude-tag-2026-10-21"`

  - `"admin-ip-allowlist-2026-10-22"`

  - `"ce-claude-code-managed-settings-2026-10-06"`

  - `"ce-connectors-2026-09-16"`

  - `"ce-project-tags-2026-10-09"`

  - `"efs-2026-10-01"`

  - `"google-managed-data-controls-2026-09-01"`

  - `"mcp-client-2026-11-21"`

  - `"platform-efs-attestation-2026-11-05"`

  - `"resumption-2026-10-08"`

  - `"thinking-display-titles-2026-12-01"`

  - `"user-profiles-billing-2026-10-01"`

#### Body parameters (form-data)

- `archive: file`

  A .zip of the marketplace directory (its contents at the root, or wrapped in one folder as a Git host's download produces), sent as a file part with a filename; DEFLATE- or STORE-compressed, at most 32 MB. A part sent without a filename, a second archive part, or any other form field is a 400; a larger archive is a 413.

  format: binary

#### Returns

- `BetaPluginMarketplaceValidationReport object`

  The outcome of validating plugin marketplace content: a report, not a
  stored object, so nothing in it can be retrieved afterwards.

  - `type: "plugin_marketplace_validation_report"`

    Always `plugin_marketplace_validation_report`.

    default: plugin_marketplace_validation_report

  - `commit_sha: string or null`

    The full SHA of the commit that was validated: for a repository, the commit that was read; for an uploaded archive, the commit recorded in the archive's comment (as a Git host's download writes it; not verified), else null.

  - `manifest_error: string or null`

    Set when nothing could be validated: the repository or archive could not be read, or marketplace.json is missing, malformed or over a limit. Null otherwise.

  - `manifest_error_code: string or null`

    A stable identifier for `manifest_error`; null when that is. For these codes, try the same request again later: `marketplace_host_rate_limited`, `marketplace_host_server_error`, `marketplace_host_timeout`, `marketplace_host_unreachable`, `marketplace_repo_access_denied`, `marketplace_validate_deadline_exceeded`, `marketplace_validate_network_error`. Any other code usually means something to fix, which `manifest_error` describes. More codes may be added. `marketplace_validate_deadline_exceeded` can recur when plugin sources outside the marketplace are too many or too large.

  - `plugin_errors: array of BetaPluginMarketplaceValidationPluginErrorObject`

    One entry per plugin a synchronization would skip entirely, keyed by the plugin's name in marketplace.json.

    - `error: string`

      Why the plugin would be skipped by a synchronization.

    - `error_code: string`

      A stable identifier for the reason — the value to branch on. For these codes, try the same request again later: `marketplace_host_rate_limited`, `marketplace_host_server_error`, `marketplace_host_timeout`, `marketplace_host_unreachable`, `marketplace_repo_access_denied`, `marketplace_sync_transient_fetch_budget_exhausted`. Any other code usually means something to fix, which `error` describes. More codes may be added.

    - `name: string`

      The plugin's name, as its entry in marketplace.json declares it.

  - `plugin_warnings: array of BetaPluginMarketplaceValidationPluginWarnings`

    One entry per plugin that has warnings, keyed by the plugin's name in marketplace.json.

    - `name: string`

      The plugin's name, as its entry in marketplace.json declares it.

    - `warnings: array of BetaPluginMarketplaceValidationPluginWarning`

      The plugin's warnings.

      - `error_code: string`

        A stable identifier for the kind of warning. `message` says what to do, if anything. More codes may be added.

      - `message: string`

        What the warning is about, such as what would be left out and why.

  - `ref: string or null`

    For a repository, the branch that was read by name: the one requested, or else the branch a synchronization of this repository is set to read. Null when no branch is named or set and the repository's default branch was read, for a request by commit SHA, and for an uploaded archive.

  - `total_plugin_count: number`

    How many plugins marketplace.json declares; 0 when it could not be read.

  - `valid: boolean`

    True when marketplace.json is well-formed and no plugin would be skipped; warnings never make it false.

#### Errors

Any method can also return the general [HTTP errors](https://platform.claude.com/docs/en/api/errors?sdk=http).

Each code below is the value of `error.details.error_code` in the response body.

- `unsupported_charset` (HTTP status 400)

  The request's `Content-Type` header names a charset other than UTF-8, ISO-8859-1 or US-ASCII. Send the request with no charset, or with one of these.

- `sandbox_egress_restricted` (HTTP status 403)

  The request came from a Claude sandbox with restricted network access, which is not allowed to make this request. Send it from outside the sandbox, or from a sandbox with unrestricted network access.

#### Example

```bash
curl https://api.anthropic.com/v1/organizations/plugin_marketplaces/validate_archive \
    -H 'Content-Type: multipart/form-data' \
    -H 'anthropic-version: 2026-10-21' \
    -H "Authorization: Bearer $ANTHROPIC_API_KEY" \
    -F 'archive=@/path/to/archive'
```

##### Response (200)

```json
{
  "commit_sha": "9fceb02d0ae598e95dc970b74767f19372d61af8",
  "manifest_error": "manifest_error",
  "manifest_error_code": "marketplace_sync_manifest_not_found",
  "plugin_errors": [
    {
      "error": "error",
      "error_code": "marketplace_sync_plugin_missing_manifest",
      "name": "name"
    }
  ],
  "plugin_warnings": [
    {
      "name": "name",
      "warnings": [
        {
          "error_code": "marketplace_sync_zipball_symlink_dangling",
          "message": "message"
        }
      ]
    }
  ],
  "ref": "main",
  "total_plugin_count": 0,
  "type": "plugin_marketplace_validation_report",
  "valid": false
}
```

## Organization › Academy › Enrollments

### List Academy Enrollments

**GET** `/v1/organizations/academy/enrollments`

List the Academy Enrollments of the organization's members. Each one shows a member's progress in one Claude Academy course.

The list includes only current members' enrollments that count toward the organization. An enrollment usually counts toward the organization that the member was signed in to when they enrolled. An enrollment can leave the list without notice, such as when a member leaves the organization or deletes their Claude Academy data.

**Accepted credentials:** an Admin API key with the `read:academy` scope.

This endpoint is available to Claude Enterprise organizations only. It is not available to Claude Platform (Claude Console) organizations, or to organizations with HIPAA readiness enabled.

#### Query parameters

- `limit: optional number`

  Number of items to return per page.

  Defaults to `20`. Ranges from `1` to `1000`.

  default: 20, minimum: 1, maximum: 1000

- `order: optional "asc" or "desc"`

  Sort direction. Defaults to `desc`, newest first.

  default: desc

  - `"asc"`

  - `"desc"`

- `order_by: optional "created_at" or "updated_at"`

  Timestamp field to sort by. Defaults to `created_at`. Enrollments with the same timestamp are sorted by `id`.

  default: created_at

  - `"created_at"`

  - `"updated_at"`

- `page: optional string`

  Optionally set to the `next_page` token from the previous response.

  minLength: 1, maxLength: 1024

- `"updated_at[gt]": optional string`

  Filter by `updated_at`, as an RFC 3339 timestamp. Set `order_by=updated_at` too. You can combine [gte], [gt], [lte] and [lt]. [gte] and [gt] also return enrollments updated slightly before the timestamp.

  format: date-time

- `"updated_at[gte]": optional string`

  Filter by `updated_at`, as an RFC 3339 timestamp. Set `order_by=updated_at` too. You can combine [gte], [gt], [lte] and [lt]. [gte] and [gt] also return enrollments updated slightly before the timestamp.

  format: date-time

- `"updated_at[lt]": optional string`

  Filter by `updated_at`, as an RFC 3339 timestamp. Set `order_by=updated_at` too. You can combine [gte], [gt], [lte] and [lt]. [gte] and [gt] also return enrollments updated slightly before the timestamp.

  format: date-time

- `"updated_at[lte]": optional string`

  Filter by `updated_at`, as an RFC 3339 timestamp. Set `order_by=updated_at` too. You can combine [gte], [gt], [lte] and [lt]. [gte] and [gt] also return enrollments updated slightly before the timestamp.

  format: date-time

#### Headers

- `"anthropic-version": optional string`

  The version of the Claude API you want to use.

  Read more about versioning and our version history [here](https://platform.claude.com/docs/en/api/versioning?sdk=http).

- `"anthropic-beta": optional array of AnthropicBeta`

  Optional header to specify the beta version(s) you want to use.

  - `string`

  - `"computer-use-2024-10-22"`

  - `"computer-use-2025-01-24"`

  - `"output-128k-2025-02-19"`

  - `"mcp-client-2025-04-04"`

  - `"mcp-client-2025-11-20"`

  - `"dev-full-thinking-2025-05-14"`

  - `"interleaved-thinking-2025-05-14"`

  - `"code-execution-2025-05-22"`

  - `"context-1m-2025-08-07"`

  - `"context-management-2025-06-27"`

  - `"model-context-window-exceeded-2025-08-26"`

  - `"fast-mode-2026-02-01"`

  - `"output-300k-2026-03-24"`

  - `"user-profiles-2026-03-24"`

  - `"user-profiles-2026-08-18"`

  - `"user-profiles-2026-09-04"`

  - `"advisor-tool-2026-03-01"`

  - `"managed-agents-2026-04-01"`

  - `"dreaming-2026-04-21"`

  - `"thinking-token-count-2026-05-13"`

  - `"server-side-fallback-2026-06-01"`

  - `"server-side-fallback-2026-07-01"`

  - `"fallback-credit-2026-06-01"`

  - `"fallback-credit-2026-07-01"`

  - `"agent-memory-2026-07-22"`

  - `"mid-conversation-tool-changes-2026-07-01"`

  - `"compact-2026-01-12"`

  - `"computer-use-2025-11-24"`

  - `"mcp-tunnels-2026-06-22"`

  - `"structured-outputs-2025-11-13"`

  - `"task-budgets-2026-03-13"`

  - `"thinking-display-updates-2026-08-18"`

  - `"mid-conversation-output-config-2026-07-01"`

  - `"thinking-binding-controls-2026-08-01"`

  - `"mid-conversation-system-clear-at-2026-08-21"`

  - `"compact-2026-09-04"`

  - `"inline-tools-2026-09-15"`

  - `"mcp-client-2026-09-15"`

  - `"ce-plugins-2026-09-01"`

  - `"spend-limit-reads-2026-09-26"`

  - `"telemetry-destinations-2026-08-11"`

  - `"webhooks-2026-10-07"`

  - `"admin-user-sign-out-2026-10-08"`

  - `"message-threads-2026-08-12"`

  - `"analytics-usage-cost-2026-08-24"`

  - `"experimental-claude-tag-2026-10-21"`

  - `"admin-ip-allowlist-2026-10-22"`

  - `"ce-claude-code-managed-settings-2026-10-06"`

  - `"ce-connectors-2026-09-16"`

  - `"ce-project-tags-2026-10-09"`

  - `"efs-2026-10-01"`

  - `"google-managed-data-controls-2026-09-01"`

  - `"mcp-client-2026-11-21"`

  - `"platform-efs-attestation-2026-11-05"`

  - `"resumption-2026-10-08"`

  - `"thinking-display-titles-2026-12-01"`

  - `"user-profiles-billing-2026-10-01"`

#### Returns

- `data: array of BetaAcademyEnrollment`

  - `type: "academy_enrollment"`

    default: academy_enrollment

  - `id: string`

    Tagged ID of the enrollment (`acen_` prefix).

  - `actor: BetaAcademyEnrollmentActor`

    The member whose enrollment this is. Check `type` before reading the other fields, because other types can be added.

    - `BetaAcademyEnrollmentUserActor object`

      The member whose enrollment this is.

      - `type: "user_actor"`

        default: user_actor

      - `email_address: string or null`

        The member's email address; null if they have no verified one.

      - `user_id: string`

        Tagged ID of the user (`user_` prefix).

  - `badge_issued_at: string or null`

    RFC 3339 timestamp of when the member's badge for the course was issued; null while the member has no badge.

    format: date-time

  - `course_id: string`

    ID of the course (`acco_` prefix).

  - `course_title: string or null`

    The course's current title, in English; null when the course is no longer offered to the organization.

  - `created_at: string`

    RFC 3339 timestamp of when the member first enrolled.

    format: date-time

  - `status: BetaAcademyEnrollmentStatus`

    How far the member got. Treat a `type` that you do not recognize as not completed.

    - `BetaAcademyEnrollmentEnrolledStatus object`

      The member has enrolled.

      - `type: "enrolled"`

        default: enrolled

    - `BetaAcademyEnrollmentInProgressStatus object`

      The member has started a lesson.

      - `type: "in_progress"`

        default: in_progress

    - `BetaAcademyEnrollmentCompletedStatus object`

      The member has completed the course.

      - `type: "completed"`

        default: completed

      - `completed_at: string or null`

        RFC 3339 timestamp of when the member completed the course; null when the date is not known.

        format: date-time

    - `BetaAcademyEnrollmentWithdrawnStatus object`

      The member has withdrawn from the course.

      - `type: "withdrawn"`

        default: withdrawn

  - `updated_at: string`

    RFC 3339 timestamp of the latest of: when Claude Academy recorded the enrollment, the last change to `status` or `badge_issued_at`, and when the member moved the enrollment to this organization.

    format: date-time

- `next_page: string or null`

  Token to provide in as `page` in the subsequent request to retrieve the next page of data.

#### Example

```bash
curl https://api.anthropic.com/v1/organizations/academy/enrollments \
    -H 'anthropic-version: 2026-10-21' \
    -H "Authorization: Bearer $ANTHROPIC_API_KEY"
```

##### Response (200)

```json
{
  "data": [
    {
      "id": "acen_01HXYZABCDEFGH",
      "actor": {
        "email_address": "user@example.com",
        "type": "user_actor",
        "user_id": "user_01WxYzAbCdEfGhJkMnPqRsTu"
      },
      "badge_issued_at": "2026-12-08T18:04:10Z",
      "course_id": "acco_tk9do23ky8ac",
      "course_title": "Claude Code 101",
      "created_at": "2026-12-03T16:20:00Z",
      "status": {
        "type": "enrolled"
      },
      "type": "academy_enrollment",
      "updated_at": "2026-12-08T18:04:10Z"
    }
  ],
  "next_page": "next_page"
}
```

## Organization › Connectors

### List Connectors

**GET** `/v1/organizations/connectors`

List the organization's Connectors, the most recently added first.

A Connector is a remote MCP server the organization has added for its members: from
the connector directory in claude.ai, as a custom connector by URL, by approving a
Connector Request, or added by Anthropic (see `created_by`). A removed connector is not
listed. `enabled` is the owner's on/off switch, and `tool_policies` are the most the
owner lets members allow for each tool, with `*` as the connector-wide default. What
each RBAC Role grants for a connector is on the List Connector RBAC Roles endpoint.

**Accepted credentials:** an Admin API key with the `read:connectors` or `read:org_audit` scope, or a Compliance Access Key with the `read:compliance_org_data` scope. That scope is accepted only while the Compliance API is enabled.

Every request must include the beta header `anthropic-beta: ce-connectors-2026-09-16`. A request without it returns `404`, exactly as if the endpoint did not exist. The Connectors API is in beta and is available to Claude Enterprise organizations only. It is not available to Claude Platform (Claude Console) organizations, or to organizations with HIPAA readiness enabled.

#### Query parameters

- `"created_at[gt]": optional string`

  RFC 3339 timestamp bound; combine [gte], [gt], [lte], [lt].

  format: date-time

- `"created_at[gte]": optional string`

  RFC 3339 timestamp bound; combine [gte], [gt], [lte], [lt].

  format: date-time

- `"created_at[lt]": optional string`

  RFC 3339 timestamp bound; combine [gte], [gt], [lte], [lt].

  format: date-time

- `"created_at[lte]": optional string`

  RFC 3339 timestamp bound; combine [gte], [gt], [lte], [lt].

  format: date-time

- `"directory_connector_ids[]": optional array of string`

  Only connectors added from these directory listings (prefixed `mcpd_`); at most 100.

- `enabled: optional boolean`

  Only connectors whose `enabled` switch has this value.

- `installation_source: optional "custom" or "directory"`

  Only connectors added this way: `directory` or `custom`.

  - `"custom"`

  - `"directory"`

- `limit: optional number`

  Page size; default 20, max 100.

  default: 20, minimum: 1, maximum: 100

- `organization_id: optional string`

  For a `read:compliance_org_data` or `read:org_audit` key created for all of a parent organization's linked organizations: a child organization of that parent to read instead of the organization the key was created in, given as the organization's UUID or its `org_`-prefixed ID. A value that is neither returns a 400; an organization that is not a child of the key's parent, or where the Connectors API is not available, returns a 404. Any other key may pass only its own organization's ID here; another organization returns a 404. A key with no organization of its own must always pass `organization_id`.

- `page: optional string`

  Opaque cursor from a previous response's `next_page`.

#### Headers

- `"anthropic-beta": array of AnthropicBeta`

  This endpoint is in beta: requests must send `ce-connectors-2026-09-16` in this header.

  - `string`

  - `"computer-use-2024-10-22"`

  - `"computer-use-2025-01-24"`

  - `"output-128k-2025-02-19"`

  - `"mcp-client-2025-04-04"`

  - `"mcp-client-2025-11-20"`

  - `"dev-full-thinking-2025-05-14"`

  - `"interleaved-thinking-2025-05-14"`

  - `"code-execution-2025-05-22"`

  - `"context-1m-2025-08-07"`

  - `"context-management-2025-06-27"`

  - `"model-context-window-exceeded-2025-08-26"`

  - `"fast-mode-2026-02-01"`

  - `"output-300k-2026-03-24"`

  - `"user-profiles-2026-03-24"`

  - `"user-profiles-2026-08-18"`

  - `"user-profiles-2026-09-04"`

  - `"advisor-tool-2026-03-01"`

  - `"managed-agents-2026-04-01"`

  - `"dreaming-2026-04-21"`

  - `"thinking-token-count-2026-05-13"`

  - `"server-side-fallback-2026-06-01"`

  - `"server-side-fallback-2026-07-01"`

  - `"fallback-credit-2026-06-01"`

  - `"fallback-credit-2026-07-01"`

  - `"agent-memory-2026-07-22"`

  - `"mid-conversation-tool-changes-2026-07-01"`

  - `"compact-2026-01-12"`

  - `"computer-use-2025-11-24"`

  - `"mcp-tunnels-2026-06-22"`

  - `"structured-outputs-2025-11-13"`

  - `"task-budgets-2026-03-13"`

  - `"thinking-display-updates-2026-08-18"`

  - `"mid-conversation-output-config-2026-07-01"`

  - `"thinking-binding-controls-2026-08-01"`

  - `"mid-conversation-system-clear-at-2026-08-21"`

  - `"compact-2026-09-04"`

  - `"inline-tools-2026-09-15"`

  - `"mcp-client-2026-09-15"`

  - `"ce-plugins-2026-09-01"`

  - `"spend-limit-reads-2026-09-26"`

  - `"telemetry-destinations-2026-08-11"`

  - `"webhooks-2026-10-07"`

  - `"admin-user-sign-out-2026-10-08"`

  - `"message-threads-2026-08-12"`

  - `"analytics-usage-cost-2026-08-24"`

  - `"experimental-claude-tag-2026-10-21"`

  - `"admin-ip-allowlist-2026-10-22"`

  - `"ce-claude-code-managed-settings-2026-10-06"`

  - `"ce-connectors-2026-09-16"`

  - `"ce-project-tags-2026-10-09"`

  - `"efs-2026-10-01"`

  - `"google-managed-data-controls-2026-09-01"`

  - `"mcp-client-2026-11-21"`

  - `"platform-efs-attestation-2026-11-05"`

  - `"resumption-2026-10-08"`

  - `"thinking-display-titles-2026-12-01"`

  - `"user-profiles-billing-2026-10-01"`

#### Returns

- `data: array of BetaConnector`

  - `type: "connector"`

    Object type. Always `connector`.

    default: connector

  - `id: string`

    Tagged ID of the connector (`mcpsrv_` prefix).

  - `created_at: string`

    RFC 3339 datetime string: when the organization added the connector.

    format: date-time

  - `created_by: BetaConnectorUserActor or BetaConnectorAPIActor or BetaConnectorSystemActor or null`

    Who added the connector: a `user_actor` for a member, an `api_actor` for an Admin API key, or a `system_actor` for an automated Anthropic process (see its `service`). null when this is not known: a connector at the URL of one of the default connectors Anthropic adds to organizations, added before 2026-07-01 UTC, when either Anthropic or a member may have added it; or, rarely, one added by an account that no longer exists. A `user_actor`'s `name` and `email_address` are null once the person has left the organization or deleted their account.

    - `BetaConnectorUserActor object`

      A member of the organization, by identity only: their user ID, name and
      email address.

      - `type: "user_actor"`

        Actor type. Always `user_actor`.

        default: user_actor

      - `email_address: string or null`

        The member's email address; null if the account was deleted.

      - `name: string or null`

        The member's full name; null if not set or the account was deleted.

      - `user_id: string`

        Tagged ID of the user (`user_` prefix).

    - `BetaConnectorAPIActor object`

      The Admin API key that acted, identified by its ID.

      - `type: "api_actor"`

        Actor type. Always `api_actor`.

        default: api_actor

      - `api_key_id: string`

        Tagged ID of the API key (`apikey_` prefix).

    - `BetaConnectorSystemActor object`

      An automated Anthropic process, acting without a member or an API key.

      - `type: "system_actor"`

        Actor type. Always `system_actor`.

        default: system_actor

      - `service: string or null`

        Which Anthropic process acted: `default-connectors`, which adds an organization's default connectors, or `connector-migration`, which turned the organization's earlier Google integrations (Gmail, Google Calendar, Google Drive) into connectors. Always set on a Connector.

  - `directory_connector: BetaDirectoryConnector or null`

    The directory listing the connector was added from; null for a custom connector.

    - `type: "directory_connector"`

      Object type. Always `directory_connector`.

      default: directory_connector

    - `id: string`

      Tagged ID of the directory listing (`mcpd_` prefix). The same for every organization; distinct from the `mcpsrv_` ID an organization's enabled connector has.

    - `description: string or null`

      The listing's one-line description; null when the listing gives none, or once delisted.

    - `directory_url: string or null`

      The listing's page in the connector directory on claude.ai; null when the listing has no page yet, or once delisted.

    - `name: string or null`

      The listing's display name as members see it; when the directory no longer lists the connector, the name it last gave it, or null.

    - `url: string or null`

      The origin (scheme://host[:port]) of the server's URL, never its path or query; null when the listing has no fixed URL (none, or one chosen at enable time), or once delisted.

  - `enabled: boolean`

    The owner's on/off switch: false exactly when `tool_policies` has a `*` entry of `blocked`.

  - `installation_source: "custom" or "directory"`

    `directory` when added from a directory listing, otherwise `custom`.

    - `"custom"`

    - `"directory"`

  - `managed_auth: boolean`

    Whether managed sign-in through the organization's identity provider is on.

  - `name: string or null`

    Display name; null when it cannot currently be read.

  - `tool_policies: array of BetaConnectorToolPolicy`

    The most the owner lets members allow for each tool. A tool without an entry is unrestricted; `*` comes first, then entries by `tool_name`, each name once.

    - `max_permission: "allow" or "ask" or "blocked"`

      The most a member may choose for the tool: `allow` (Claude calls it without asking), `ask` (the member approves each call) or `blocked` (the tool cannot be used).

      - `"allow"`

      - `"ask"`

      - `"blocked"`

    - `tool_name: string`

      The tool's name, or `*` for the connector-wide default.

  - `updated_at: string`

    RFC 3339 datetime string: when the connector's name, URL or other settings last changed. Setting a tool restriction alone does not change it.

    format: date-time

  - `updated_by: BetaConnectorUserActor or BetaConnectorAPIActor or null`

    Who last changed the connector's own settings; null until someone has, or when the last change was Anthropic's. A `user_actor`'s `name` and `email_address` follow the same rule as on `created_by`.

    - `BetaConnectorUserActor object`

      A member of the organization, by identity only: their user ID, name and
      email address.

    - `BetaConnectorAPIActor object`

      The Admin API key that acted, identified by its ID.

  - `url: string or null`

    The origin (scheme://host[:port]) of the connector's URL, never its path or query; null when the stored URL has no publishable origin.

- `next_page: string or null`

  Token to provide in as `page` in the subsequent request to retrieve the next page of data.

#### Errors

Any method can also return the general [HTTP errors](https://platform.claude.com/docs/en/api/errors?sdk=http).

Each code below is the value of `error.details.error_code` in the response body.

- `too_many_connectors` (HTTP status 400)

  The organization has more connectors than this endpoint can list or, with the `enabled` filter, more connector tool restrictions than it can filter by, and retrying will not help. The message says whether listing without `enabled` will.

#### Example

```bash
curl https://api.anthropic.com/v1/organizations/connectors \
    -H 'anthropic-version: 2026-10-21' \
    -H 'anthropic-beta: ce-connectors-2026-09-16' \
    -H "Authorization: Bearer $ANTHROPIC_API_KEY"
```

##### Response (200)

```json
{
  "data": [
    {
      "id": "id",
      "created_at": "2019-12-27T18:11:19.117Z",
      "created_by": {
        "email_address": "email_address",
        "name": "name",
        "type": "user_actor",
        "user_id": "user_id"
      },
      "directory_connector": {
        "id": "id",
        "description": "description",
        "directory_url": "directory_url",
        "name": "name",
        "type": "directory_connector",
        "url": "url"
      },
      "enabled": true,
      "installation_source": "custom",
      "managed_auth": true,
      "name": "name",
      "tool_policies": [
        {
          "max_permission": "allow",
          "tool_name": "tool_name"
        }
      ],
      "type": "connector",
      "updated_at": "2019-12-27T18:11:19.117Z",
      "updated_by": {
        "email_address": "email_address",
        "name": "name",
        "type": "user_actor",
        "user_id": "user_id"
      },
      "url": "url"
    }
  ],
  "next_page": "next_page"
}
```

### Get Connector

**GET** `/v1/organizations/connectors/{connector_id}`

Retrieve one of the organization's Connectors by ID.

A connector the organization has removed returns `404`.

**Accepted credentials:** an Admin API key with the `read:connectors` or `read:org_audit` scope, or a Compliance Access Key with the `read:compliance_org_data` scope. That scope is accepted only while the Compliance API is enabled.

Every request must include the beta header `anthropic-beta: ce-connectors-2026-09-16`. A request without it returns `404`, exactly as if the endpoint did not exist. The Connectors API is in beta and is available to Claude Enterprise organizations only. It is not available to Claude Platform (Claude Console) organizations, or to organizations with HIPAA readiness enabled.

#### Path parameters

- `connector_id: string`

  ID of the Connector (prefixed `mcpsrv_`).

#### Query parameters

- `organization_id: optional string`

  For a `read:compliance_org_data` or `read:org_audit` key created for all of a parent organization's linked organizations: a child organization of that parent to read instead of the organization the key was created in, given as the organization's UUID or its `org_`-prefixed ID. A value that is neither returns a 400; an organization that is not a child of the key's parent, or where the Connectors API is not available, returns a 404. Any other key may pass only its own organization's ID here; another organization returns a 404. A key with no organization of its own must always pass `organization_id`.

#### Headers

- `"anthropic-beta": array of AnthropicBeta`

  This endpoint is in beta: requests must send `ce-connectors-2026-09-16` in this header.

  - `string`

  - `"computer-use-2024-10-22"`

  - `"computer-use-2025-01-24"`

  - `"output-128k-2025-02-19"`

  - `"mcp-client-2025-04-04"`

  - `"mcp-client-2025-11-20"`

  - `"dev-full-thinking-2025-05-14"`

  - `"interleaved-thinking-2025-05-14"`

  - `"code-execution-2025-05-22"`

  - `"context-1m-2025-08-07"`

  - `"context-management-2025-06-27"`

  - `"model-context-window-exceeded-2025-08-26"`

  - `"fast-mode-2026-02-01"`

  - `"output-300k-2026-03-24"`

  - `"user-profiles-2026-03-24"`

  - `"user-profiles-2026-08-18"`

  - `"user-profiles-2026-09-04"`

  - `"advisor-tool-2026-03-01"`

  - `"managed-agents-2026-04-01"`

  - `"dreaming-2026-04-21"`

  - `"thinking-token-count-2026-05-13"`

  - `"server-side-fallback-2026-06-01"`

  - `"server-side-fallback-2026-07-01"`

  - `"fallback-credit-2026-06-01"`

  - `"fallback-credit-2026-07-01"`

  - `"agent-memory-2026-07-22"`

  - `"mid-conversation-tool-changes-2026-07-01"`

  - `"compact-2026-01-12"`

  - `"computer-use-2025-11-24"`

  - `"mcp-tunnels-2026-06-22"`

  - `"structured-outputs-2025-11-13"`

  - `"task-budgets-2026-03-13"`

  - `"thinking-display-updates-2026-08-18"`

  - `"mid-conversation-output-config-2026-07-01"`

  - `"thinking-binding-controls-2026-08-01"`

  - `"mid-conversation-system-clear-at-2026-08-21"`

  - `"compact-2026-09-04"`

  - `"inline-tools-2026-09-15"`

  - `"mcp-client-2026-09-15"`

  - `"ce-plugins-2026-09-01"`

  - `"spend-limit-reads-2026-09-26"`

  - `"telemetry-destinations-2026-08-11"`

  - `"webhooks-2026-10-07"`

  - `"admin-user-sign-out-2026-10-08"`

  - `"message-threads-2026-08-12"`

  - `"analytics-usage-cost-2026-08-24"`

  - `"experimental-claude-tag-2026-10-21"`

  - `"admin-ip-allowlist-2026-10-22"`

  - `"ce-claude-code-managed-settings-2026-10-06"`

  - `"ce-connectors-2026-09-16"`

  - `"ce-project-tags-2026-10-09"`

  - `"efs-2026-10-01"`

  - `"google-managed-data-controls-2026-09-01"`

  - `"mcp-client-2026-11-21"`

  - `"platform-efs-attestation-2026-11-05"`

  - `"resumption-2026-10-08"`

  - `"thinking-display-titles-2026-12-01"`

  - `"user-profiles-billing-2026-10-01"`

#### Returns

- `BetaConnector object`

  A remote MCP server the organization has added. `enabled` is false exactly when
  `tool_policies` has a `*` entry of `blocked`, and `installation_source` is
  `directory` exactly when `directory_connector` is set.

  - `type: "connector"`

    Object type. Always `connector`.

    default: connector

  - `id: string`

    Tagged ID of the connector (`mcpsrv_` prefix).

  - `created_at: string`

    RFC 3339 datetime string: when the organization added the connector.

    format: date-time

  - `created_by: BetaConnectorUserActor or BetaConnectorAPIActor or BetaConnectorSystemActor or null`

    Who added the connector: a `user_actor` for a member, an `api_actor` for an Admin API key, or a `system_actor` for an automated Anthropic process (see its `service`). null when this is not known: a connector at the URL of one of the default connectors Anthropic adds to organizations, added before 2026-07-01 UTC, when either Anthropic or a member may have added it; or, rarely, one added by an account that no longer exists. A `user_actor`'s `name` and `email_address` are null once the person has left the organization or deleted their account.

    - `BetaConnectorUserActor object`

      A member of the organization, by identity only: their user ID, name and
      email address.

      - `type: "user_actor"`

        Actor type. Always `user_actor`.

        default: user_actor

      - `email_address: string or null`

        The member's email address; null if the account was deleted.

      - `name: string or null`

        The member's full name; null if not set or the account was deleted.

      - `user_id: string`

        Tagged ID of the user (`user_` prefix).

    - `BetaConnectorAPIActor object`

      The Admin API key that acted, identified by its ID.

      - `type: "api_actor"`

        Actor type. Always `api_actor`.

        default: api_actor

      - `api_key_id: string`

        Tagged ID of the API key (`apikey_` prefix).

    - `BetaConnectorSystemActor object`

      An automated Anthropic process, acting without a member or an API key.

      - `type: "system_actor"`

        Actor type. Always `system_actor`.

        default: system_actor

      - `service: string or null`

        Which Anthropic process acted: `default-connectors`, which adds an organization's default connectors, or `connector-migration`, which turned the organization's earlier Google integrations (Gmail, Google Calendar, Google Drive) into connectors. Always set on a Connector.

  - `directory_connector: BetaDirectoryConnector or null`

    The directory listing the connector was added from; null for a custom connector.

    - `type: "directory_connector"`

      Object type. Always `directory_connector`.

      default: directory_connector

    - `id: string`

      Tagged ID of the directory listing (`mcpd_` prefix). The same for every organization; distinct from the `mcpsrv_` ID an organization's enabled connector has.

    - `description: string or null`

      The listing's one-line description; null when the listing gives none, or once delisted.

    - `directory_url: string or null`

      The listing's page in the connector directory on claude.ai; null when the listing has no page yet, or once delisted.

    - `name: string or null`

      The listing's display name as members see it; when the directory no longer lists the connector, the name it last gave it, or null.

    - `url: string or null`

      The origin (scheme://host[:port]) of the server's URL, never its path or query; null when the listing has no fixed URL (none, or one chosen at enable time), or once delisted.

  - `enabled: boolean`

    The owner's on/off switch: false exactly when `tool_policies` has a `*` entry of `blocked`.

  - `installation_source: "custom" or "directory"`

    `directory` when added from a directory listing, otherwise `custom`.

    - `"custom"`

    - `"directory"`

  - `managed_auth: boolean`

    Whether managed sign-in through the organization's identity provider is on.

  - `name: string or null`

    Display name; null when it cannot currently be read.

  - `tool_policies: array of BetaConnectorToolPolicy`

    The most the owner lets members allow for each tool. A tool without an entry is unrestricted; `*` comes first, then entries by `tool_name`, each name once.

    - `max_permission: "allow" or "ask" or "blocked"`

      The most a member may choose for the tool: `allow` (Claude calls it without asking), `ask` (the member approves each call) or `blocked` (the tool cannot be used).

      - `"allow"`

      - `"ask"`

      - `"blocked"`

    - `tool_name: string`

      The tool's name, or `*` for the connector-wide default.

  - `updated_at: string`

    RFC 3339 datetime string: when the connector's name, URL or other settings last changed. Setting a tool restriction alone does not change it.

    format: date-time

  - `updated_by: BetaConnectorUserActor or BetaConnectorAPIActor or null`

    Who last changed the connector's own settings; null until someone has, or when the last change was Anthropic's. A `user_actor`'s `name` and `email_address` follow the same rule as on `created_by`.

    - `BetaConnectorUserActor object`

      A member of the organization, by identity only: their user ID, name and
      email address.

    - `BetaConnectorAPIActor object`

      The Admin API key that acted, identified by its ID.

  - `url: string or null`

    The origin (scheme://host[:port]) of the connector's URL, never its path or query; null when the stored URL has no publishable origin.

#### Example

```bash
curl https://api.anthropic.com/v1/organizations/connectors/$CONNECTOR_ID \
    -H 'anthropic-version: 2026-10-21' \
    -H 'anthropic-beta: ce-connectors-2026-09-16' \
    -H "Authorization: Bearer $ANTHROPIC_API_KEY"
```

##### Response (200)

```json
{
  "id": "id",
  "created_at": "2019-12-27T18:11:19.117Z",
  "created_by": {
    "email_address": "email_address",
    "name": "name",
    "type": "user_actor",
    "user_id": "user_id"
  },
  "directory_connector": {
    "id": "id",
    "description": "description",
    "directory_url": "directory_url",
    "name": "name",
    "type": "directory_connector",
    "url": "url"
  },
  "enabled": true,
  "installation_source": "custom",
  "managed_auth": true,
  "name": "name",
  "tool_policies": [
    {
      "max_permission": "allow",
      "tool_name": "tool_name"
    }
  ],
  "type": "connector",
  "updated_at": "2019-12-27T18:11:19.117Z",
  "updated_by": {
    "email_address": "email_address",
    "name": "name",
    "type": "user_actor",
    "user_id": "user_id"
  },
  "url": "url"
}
```

## Organization › Connectors › RBAC Roles

### List Connector RBAC Roles

**GET** `/v1/organizations/connectors/{connector_id}/rbac_roles`

List what each of the organization's RBAC Roles grants for one Connector.

There is one entry per RBAC Role the organization has, whether or not the role grants
the connector, in the order the List RBAC Roles endpoint returns the roles. RBAC Roles
limit only members whose organization role is `managed`. Such a member may use the
connector when any RBAC Role they hold grants it, and the Connector's `enabled` switch
and `tool_policies` still apply. An organization with no RBAC Roles gets an empty
list. Read a role's `display_name` with the Get RBAC Role endpoint, which needs its
own scopes.

An entry's `permission` is `unknown` when this endpoint did not determine that role's
access, because the role holds more permissions than this endpoint reads or was no
longer found when its permissions were read. Do not read `unknown` as `blocked`. Read
the page again, and if the value persists, list that role's permissions with the List
RBAC Role Permissions endpoint, which needs one of its own scopes, such as
`read:org_audit`.

**Accepted credentials:** an Admin API key with the `read:connectors` or `read:org_audit` scope, or a Compliance Access Key with the `read:compliance_org_data` scope. That scope is accepted only while the Compliance API is enabled.

Every request must include the beta header `anthropic-beta: ce-connectors-2026-09-16`. A request without it returns `404`, exactly as if the endpoint did not exist. The Connectors API is in beta and is available to Claude Enterprise organizations only. It is not available to Claude Platform (Claude Console) organizations, or to organizations with HIPAA readiness enabled.

#### Path parameters

- `connector_id: string`

  ID of the Connector (prefixed `mcpsrv_`).

#### Query parameters

- `limit: optional number`

  Page size; default 20, max 100.

  default: 20, minimum: 1, maximum: 100

- `organization_id: optional string`

  For a `read:compliance_org_data` or `read:org_audit` key created for all of a parent organization's linked organizations: a child organization of that parent to read instead of the organization the key was created in, given as the organization's UUID or its `org_`-prefixed ID. A value that is neither returns a 400; an organization that is not a child of the key's parent, or where the Connectors API is not available, returns a 404. Any other key may pass only its own organization's ID here; another organization returns a 404. A key with no organization of its own must always pass `organization_id`.

- `page: optional string`

  Opaque cursor from a previous response's `next_page`.

#### Headers

- `"anthropic-beta": array of AnthropicBeta`

  This endpoint is in beta: requests must send `ce-connectors-2026-09-16` in this header.

  - `string`

  - `"computer-use-2024-10-22"`

  - `"computer-use-2025-01-24"`

  - `"output-128k-2025-02-19"`

  - `"mcp-client-2025-04-04"`

  - `"mcp-client-2025-11-20"`

  - `"dev-full-thinking-2025-05-14"`

  - `"interleaved-thinking-2025-05-14"`

  - `"code-execution-2025-05-22"`

  - `"context-1m-2025-08-07"`

  - `"context-management-2025-06-27"`

  - `"model-context-window-exceeded-2025-08-26"`

  - `"fast-mode-2026-02-01"`

  - `"output-300k-2026-03-24"`

  - `"user-profiles-2026-03-24"`

  - `"user-profiles-2026-08-18"`

  - `"user-profiles-2026-09-04"`

  - `"advisor-tool-2026-03-01"`

  - `"managed-agents-2026-04-01"`

  - `"dreaming-2026-04-21"`

  - `"thinking-token-count-2026-05-13"`

  - `"server-side-fallback-2026-06-01"`

  - `"server-side-fallback-2026-07-01"`

  - `"fallback-credit-2026-06-01"`

  - `"fallback-credit-2026-07-01"`

  - `"agent-memory-2026-07-22"`

  - `"mid-conversation-tool-changes-2026-07-01"`

  - `"compact-2026-01-12"`

  - `"computer-use-2025-11-24"`

  - `"mcp-tunnels-2026-06-22"`

  - `"structured-outputs-2025-11-13"`

  - `"task-budgets-2026-03-13"`

  - `"thinking-display-updates-2026-08-18"`

  - `"mid-conversation-output-config-2026-07-01"`

  - `"thinking-binding-controls-2026-08-01"`

  - `"mid-conversation-system-clear-at-2026-08-21"`

  - `"compact-2026-09-04"`

  - `"inline-tools-2026-09-15"`

  - `"mcp-client-2026-09-15"`

  - `"ce-plugins-2026-09-01"`

  - `"spend-limit-reads-2026-09-26"`

  - `"telemetry-destinations-2026-08-11"`

  - `"webhooks-2026-10-07"`

  - `"admin-user-sign-out-2026-10-08"`

  - `"message-threads-2026-08-12"`

  - `"analytics-usage-cost-2026-08-24"`

  - `"experimental-claude-tag-2026-10-21"`

  - `"admin-ip-allowlist-2026-10-22"`

  - `"ce-claude-code-managed-settings-2026-10-06"`

  - `"ce-connectors-2026-09-16"`

  - `"ce-project-tags-2026-10-09"`

  - `"efs-2026-10-01"`

  - `"google-managed-data-controls-2026-09-01"`

  - `"mcp-client-2026-11-21"`

  - `"platform-efs-attestation-2026-11-05"`

  - `"resumption-2026-10-08"`

  - `"thinking-display-titles-2026-12-01"`

  - `"user-profiles-billing-2026-10-01"`

#### Returns

- `data: array of BetaConnectorRBACRole`

  - `type: "connector_rbac_role"`

    Object type. Always `connector_rbac_role`.

    default: connector_rbac_role

  - `connector_id: string`

    Tagged ID of the connector (`mcpsrv_` prefix).

  - `granted_via: "all_connectors" or "connector" or null`

    null when `permission` is `blocked` or `unknown`; otherwise `connector` when a tool-access grant of the role is on this connector or one of its tools, and `all_connectors` when only the role's grant on all connectors grants it. It says where a grant exists, not which grant set the level.

    - `"all_connectors"`

    - `"connector"`

  - `permission: "allow" or "ask" or "blocked" or 2 more`

    `allow` (members need not approve each tool call), `ask` (members approve tool calls), `blocked` (the role does not grant the connector), `custom` (the role grants some of the connector's tools individually) or `unknown` (this endpoint did not read the role's grants, because the role holds more permissions than this endpoint reads or was no longer found when its grants were read; list them with the List RBAC Role Permissions endpoint).

    - `"allow"`

    - `"ask"`

    - `"blocked"`

    - `"custom"`

    - `"unknown"`

  - `rbac_role_id: string`

    Tagged ID of the RBAC Role (`rbac_role_` prefix), as the RBAC Roles endpoints list it.

- `next_page: string or null`

  Token to provide in as `page` in the subsequent request to retrieve the next page of data.

#### Example

```bash
curl https://api.anthropic.com/v1/organizations/connectors/$CONNECTOR_ID/rbac_roles \
    -H 'anthropic-version: 2026-10-21' \
    -H 'anthropic-beta: ce-connectors-2026-09-16' \
    -H "Authorization: Bearer $ANTHROPIC_API_KEY"
```

##### Response (200)

```json
{
  "data": [
    {
      "connector_id": "connector_id",
      "granted_via": "all_connectors",
      "permission": "allow",
      "rbac_role_id": "rbac_role_id",
      "type": "connector_rbac_role"
    }
  ],
  "next_page": "next_page"
}
```

## Organization › Connector Requests

### List Connector Requests

**GET** `/v1/organizations/connector_requests`

List the organization's Connector Requests, the most recently requested first.

A Connector Request gathers the requests that the organization's members make, in
claude.ai's connector directory, for one connector. There is one per directory connector
that a current member has asked for, identified by `directory_connector.id`, with no ID
of its own. Its `status` is `pending` while any member is waiting for a decision, and
otherwise reports the most recent decision, made through this API or by an owner in
claude.ai. When a member asks again after a decision, the same Connector Request
returns to `pending`. Only current members' requests count: when a member leaves,
their requests stop counting, and a Connector Request with no requester left is no
longer returned.

Filters combine, and apply again on every page, so a Connector Request decided while
you page through `status[]=pending` drops out of later pages, and one asked for again
while you page can appear twice or be skipped. A recent decision or block change,
made through this API or in claude.ai, may not show in reads right away.

**Accepted credentials:** an Admin API key with the `read:connectors` or `read:org_audit` scope, or a Compliance Access Key with the `read:compliance_org_data` scope. That scope is accepted only while the Compliance API is enabled.

Every request must include the beta header `anthropic-beta: ce-connectors-2026-09-16`. A request without it returns `404`, exactly as if the endpoint did not exist. The Connectors API is in beta and is available to Claude Enterprise organizations only. It is not available to Claude Platform (Claude Console) organizations, or to organizations with HIPAA readiness enabled.

#### Query parameters

- `"actor_ids[]": optional array of string`

  Only the Connector Requests these members asked for (user IDs, prefixed `user_`); at most 100.

- `"directory_connector_ids[]": optional array of string`

  Only the Connector Requests for these directory connectors (prefixed `mcpd_`); at most 100.

- `limit: optional number`

  Page size; default 20, max 100.

  default: 20, minimum: 1, maximum: 100

- `organization_id: optional string`

  For a `read:compliance_org_data` or `read:org_audit` key created for all of a parent organization's linked organizations: a child organization of that parent to read instead of the organization the key was created in, given as the organization's UUID or its `org_`-prefixed ID. A value that is neither returns a 400; an organization that is not a child of the key's parent, or where the Connectors API is not available, returns a 404. Any other key may pass only its own organization's ID here; another organization returns a 404. A key with no organization of its own must always pass `organization_id`.

- `page: optional string`

  Opaque cursor from a previous response's `next_page`.

- `"status[]": optional array of BetaConnectorRequestStatus`

  Only Connector Requests with these statuses. Omit for all.

  - `"approved"`

  - `"denied"`

  - `"pending"`

#### Headers

- `"anthropic-beta": array of AnthropicBeta`

  This endpoint is in beta: requests must send `ce-connectors-2026-09-16` in this header.

  - `string`

  - `"computer-use-2024-10-22"`

  - `"computer-use-2025-01-24"`

  - `"output-128k-2025-02-19"`

  - `"mcp-client-2025-04-04"`

  - `"mcp-client-2025-11-20"`

  - `"dev-full-thinking-2025-05-14"`

  - `"interleaved-thinking-2025-05-14"`

  - `"code-execution-2025-05-22"`

  - `"context-1m-2025-08-07"`

  - `"context-management-2025-06-27"`

  - `"model-context-window-exceeded-2025-08-26"`

  - `"fast-mode-2026-02-01"`

  - `"output-300k-2026-03-24"`

  - `"user-profiles-2026-03-24"`

  - `"user-profiles-2026-08-18"`

  - `"user-profiles-2026-09-04"`

  - `"advisor-tool-2026-03-01"`

  - `"managed-agents-2026-04-01"`

  - `"dreaming-2026-04-21"`

  - `"thinking-token-count-2026-05-13"`

  - `"server-side-fallback-2026-06-01"`

  - `"server-side-fallback-2026-07-01"`

  - `"fallback-credit-2026-06-01"`

  - `"fallback-credit-2026-07-01"`

  - `"agent-memory-2026-07-22"`

  - `"mid-conversation-tool-changes-2026-07-01"`

  - `"compact-2026-01-12"`

  - `"computer-use-2025-11-24"`

  - `"mcp-tunnels-2026-06-22"`

  - `"structured-outputs-2025-11-13"`

  - `"task-budgets-2026-03-13"`

  - `"thinking-display-updates-2026-08-18"`

  - `"mid-conversation-output-config-2026-07-01"`

  - `"thinking-binding-controls-2026-08-01"`

  - `"mid-conversation-system-clear-at-2026-08-21"`

  - `"compact-2026-09-04"`

  - `"inline-tools-2026-09-15"`

  - `"mcp-client-2026-09-15"`

  - `"ce-plugins-2026-09-01"`

  - `"spend-limit-reads-2026-09-26"`

  - `"telemetry-destinations-2026-08-11"`

  - `"webhooks-2026-10-07"`

  - `"admin-user-sign-out-2026-10-08"`

  - `"message-threads-2026-08-12"`

  - `"analytics-usage-cost-2026-08-24"`

  - `"experimental-claude-tag-2026-10-21"`

  - `"admin-ip-allowlist-2026-10-22"`

  - `"ce-claude-code-managed-settings-2026-10-06"`

  - `"ce-connectors-2026-09-16"`

  - `"ce-project-tags-2026-10-09"`

  - `"efs-2026-10-01"`

  - `"google-managed-data-controls-2026-09-01"`

  - `"mcp-client-2026-11-21"`

  - `"platform-efs-attestation-2026-11-05"`

  - `"resumption-2026-10-08"`

  - `"thinking-display-titles-2026-12-01"`

  - `"user-profiles-billing-2026-10-01"`

#### Returns

- `data: array of BetaConnectorRequest`

  - `type: "connector_request"`

    Object type. Always `connector_request`.

    default: connector_request

  - `blocked: boolean`

    Whether a Connector Request Block is set on the connector, so that members cannot ask for it.

  - `connector_id: string or null`

    ID of the organization's Connector for this listing (prefixed `mcpsrv_`), however it was added. null while the organization has none, including after it removed one.

  - `created_at: string`

    RFC 3339 datetime string: when the earliest of its current requesters asked.

    format: date-time

  - `directory_connector: BetaDirectoryConnector`

    The directory connector the members asked for.

    - `type: "directory_connector"`

      Object type. Always `directory_connector`.

      default: directory_connector

    - `id: string`

      Tagged ID of the directory listing (`mcpd_` prefix). The same for every organization; distinct from the `mcpsrv_` ID an organization's enabled connector has.

    - `description: string or null`

      The listing's one-line description; null when the listing gives none, or once delisted.

    - `directory_url: string or null`

      The listing's page in the connector directory on claude.ai; null when the listing has no page yet, or once delisted.

    - `name: string or null`

      The listing's display name as members see it; when the directory no longer lists the connector, the name it last gave it, or null.

    - `url: string or null`

      The origin (scheme://host[:port]) of the server's URL, never its path or query; null when the listing has no fixed URL (none, or one chosen at enable time), or once delisted.

  - `latest_requested_at: string`

    RFC 3339 datetime string: when a member most recently asked.

    format: date-time

  - `resolution_id: string or null`

    Identifies the decision that `status` reports (prefixed `rsln_`); the same on every requester that decision answered. null while `pending`, or when that decision was made before decisions had identifiers.

  - `resolved_at: string or null`

    RFC 3339 datetime string: when the decision that `status` reports was made; null while `pending`.

    format: date-time

  - `resolved_by: BetaConnectorRequestResolvedBy or null`

    Who made the decision that `status` reports: an `api_actor` for an Admin API key, named even after the key is deleted, or a `user_actor` for an owner in claude.ai. null while `pending`, when the deciding owner has left the organization or deleted their account, or when Anthropic enabled the connector.

    - `BetaConnectorUserActor object`

      A member of the organization, by identity only: their user ID, name and
      email address.

      - `type: "user_actor"`

        Actor type. Always `user_actor`.

        default: user_actor

      - `email_address: string or null`

        The member's email address; null if the account was deleted.

      - `name: string or null`

        The member's full name; null if not set or the account was deleted.

      - `user_id: string`

        Tagged ID of the user (`user_` prefix).

    - `BetaConnectorAPIActor object`

      The Admin API key that acted, identified by its ID.

      - `type: "api_actor"`

        Actor type. Always `api_actor`.

        default: api_actor

      - `api_key_id: string`

        Tagged ID of the API key (`apikey_` prefix).

  - `status: BetaConnectorRequestStatus`

    `pending` while any member is waiting for a decision; otherwise the most recent decision, `approved` or `denied`, whether made through this API or in claude.ai. It reports the requests, not whether the connector is enabled now.

    - `"approved"`

    - `"denied"`

    - `"pending"`

- `next_page: string or null`

  Token to provide in as `page` in the subsequent request to retrieve the next page of data.

#### Errors

Any method can also return the general [HTTP errors](https://platform.claude.com/docs/en/api/errors?sdk=http).

Each code below is the value of `error.details.error_code` in the response body.

- `too_many_connector_requests` (HTTP status 400)

  There are more connector requests than this endpoint can read in one call, and retrying will not help. The message says which filter, if any, narrows the call.

#### Example

```bash
curl https://api.anthropic.com/v1/organizations/connector_requests \
    -H 'anthropic-version: 2026-10-21' \
    -H 'anthropic-beta: ce-connectors-2026-09-16' \
    -H "Authorization: Bearer $ANTHROPIC_API_KEY"
```

##### Response (200)

```json
{
  "data": [
    {
      "blocked": true,
      "connector_id": "connector_id",
      "created_at": "2019-12-27T18:11:19.117Z",
      "directory_connector": {
        "id": "id",
        "description": "description",
        "directory_url": "directory_url",
        "name": "name",
        "type": "directory_connector",
        "url": "url"
      },
      "latest_requested_at": "2019-12-27T18:11:19.117Z",
      "resolution_id": "resolution_id",
      "resolved_at": "2019-12-27T18:11:19.117Z",
      "resolved_by": {
        "email_address": "email_address",
        "name": "name",
        "type": "user_actor",
        "user_id": "user_id"
      },
      "status": "approved",
      "type": "connector_request"
    }
  ],
  "next_page": "next_page"
}
```

### Get Connector Request

**GET** `/v1/organizations/connector_requests/{directory_connector_id}`

Retrieve the organization's Connector Request for one directory connector.

Returns `404` when no current member of the organization has asked for the connector.

**Accepted credentials:** an Admin API key with the `read:connectors` or `read:org_audit` scope, or a Compliance Access Key with the `read:compliance_org_data` scope. That scope is accepted only while the Compliance API is enabled.

Every request must include the beta header `anthropic-beta: ce-connectors-2026-09-16`. A request without it returns `404`, exactly as if the endpoint did not exist. The Connectors API is in beta and is available to Claude Enterprise organizations only. It is not available to Claude Platform (Claude Console) organizations, or to organizations with HIPAA readiness enabled.

#### Path parameters

- `directory_connector_id: string`

  ID of the connector's listing in the connector directory (prefixed `mcpd_`), the same ID as `directory_connector.id` on Connector Requests and Connector Request Blocks.

#### Query parameters

- `organization_id: optional string`

  For a `read:compliance_org_data` or `read:org_audit` key created for all of a parent organization's linked organizations: a child organization of that parent to read instead of the organization the key was created in, given as the organization's UUID or its `org_`-prefixed ID. A value that is neither returns a 400; an organization that is not a child of the key's parent, or where the Connectors API is not available, returns a 404. Any other key may pass only its own organization's ID here; another organization returns a 404. A key with no organization of its own must always pass `organization_id`.

#### Headers

- `"anthropic-beta": array of AnthropicBeta`

  This endpoint is in beta: requests must send `ce-connectors-2026-09-16` in this header.

  - `string`

  - `"computer-use-2024-10-22"`

  - `"computer-use-2025-01-24"`

  - `"output-128k-2025-02-19"`

  - `"mcp-client-2025-04-04"`

  - `"mcp-client-2025-11-20"`

  - `"dev-full-thinking-2025-05-14"`

  - `"interleaved-thinking-2025-05-14"`

  - `"code-execution-2025-05-22"`

  - `"context-1m-2025-08-07"`

  - `"context-management-2025-06-27"`

  - `"model-context-window-exceeded-2025-08-26"`

  - `"fast-mode-2026-02-01"`

  - `"output-300k-2026-03-24"`

  - `"user-profiles-2026-03-24"`

  - `"user-profiles-2026-08-18"`

  - `"user-profiles-2026-09-04"`

  - `"advisor-tool-2026-03-01"`

  - `"managed-agents-2026-04-01"`

  - `"dreaming-2026-04-21"`

  - `"thinking-token-count-2026-05-13"`

  - `"server-side-fallback-2026-06-01"`

  - `"server-side-fallback-2026-07-01"`

  - `"fallback-credit-2026-06-01"`

  - `"fallback-credit-2026-07-01"`

  - `"agent-memory-2026-07-22"`

  - `"mid-conversation-tool-changes-2026-07-01"`

  - `"compact-2026-01-12"`

  - `"computer-use-2025-11-24"`

  - `"mcp-tunnels-2026-06-22"`

  - `"structured-outputs-2025-11-13"`

  - `"task-budgets-2026-03-13"`

  - `"thinking-display-updates-2026-08-18"`

  - `"mid-conversation-output-config-2026-07-01"`

  - `"thinking-binding-controls-2026-08-01"`

  - `"mid-conversation-system-clear-at-2026-08-21"`

  - `"compact-2026-09-04"`

  - `"inline-tools-2026-09-15"`

  - `"mcp-client-2026-09-15"`

  - `"ce-plugins-2026-09-01"`

  - `"spend-limit-reads-2026-09-26"`

  - `"telemetry-destinations-2026-08-11"`

  - `"webhooks-2026-10-07"`

  - `"admin-user-sign-out-2026-10-08"`

  - `"message-threads-2026-08-12"`

  - `"analytics-usage-cost-2026-08-24"`

  - `"experimental-claude-tag-2026-10-21"`

  - `"admin-ip-allowlist-2026-10-22"`

  - `"ce-claude-code-managed-settings-2026-10-06"`

  - `"ce-connectors-2026-09-16"`

  - `"ce-project-tags-2026-10-09"`

  - `"efs-2026-10-01"`

  - `"google-managed-data-controls-2026-09-01"`

  - `"mcp-client-2026-11-21"`

  - `"platform-efs-attestation-2026-11-05"`

  - `"resumption-2026-10-08"`

  - `"thinking-display-titles-2026-12-01"`

  - `"user-profiles-billing-2026-10-01"`

#### Returns

- `BetaConnectorRequest object`

  The requests the organization's current members made for one directory connector,
  gathered into one object. It has no ID of its own and is addressed by
  `directory_connector.id`.

  - `type: "connector_request"`

    Object type. Always `connector_request`.

    default: connector_request

  - `blocked: boolean`

    Whether a Connector Request Block is set on the connector, so that members cannot ask for it.

  - `connector_id: string or null`

    ID of the organization's Connector for this listing (prefixed `mcpsrv_`), however it was added. null while the organization has none, including after it removed one.

  - `created_at: string`

    RFC 3339 datetime string: when the earliest of its current requesters asked.

    format: date-time

  - `directory_connector: BetaDirectoryConnector`

    The directory connector the members asked for.

    - `type: "directory_connector"`

      Object type. Always `directory_connector`.

      default: directory_connector

    - `id: string`

      Tagged ID of the directory listing (`mcpd_` prefix). The same for every organization; distinct from the `mcpsrv_` ID an organization's enabled connector has.

    - `description: string or null`

      The listing's one-line description; null when the listing gives none, or once delisted.

    - `directory_url: string or null`

      The listing's page in the connector directory on claude.ai; null when the listing has no page yet, or once delisted.

    - `name: string or null`

      The listing's display name as members see it; when the directory no longer lists the connector, the name it last gave it, or null.

    - `url: string or null`

      The origin (scheme://host[:port]) of the server's URL, never its path or query; null when the listing has no fixed URL (none, or one chosen at enable time), or once delisted.

  - `latest_requested_at: string`

    RFC 3339 datetime string: when a member most recently asked.

    format: date-time

  - `resolution_id: string or null`

    Identifies the decision that `status` reports (prefixed `rsln_`); the same on every requester that decision answered. null while `pending`, or when that decision was made before decisions had identifiers.

  - `resolved_at: string or null`

    RFC 3339 datetime string: when the decision that `status` reports was made; null while `pending`.

    format: date-time

  - `resolved_by: BetaConnectorRequestResolvedBy or null`

    Who made the decision that `status` reports: an `api_actor` for an Admin API key, named even after the key is deleted, or a `user_actor` for an owner in claude.ai. null while `pending`, when the deciding owner has left the organization or deleted their account, or when Anthropic enabled the connector.

    - `BetaConnectorUserActor object`

      A member of the organization, by identity only: their user ID, name and
      email address.

      - `type: "user_actor"`

        Actor type. Always `user_actor`.

        default: user_actor

      - `email_address: string or null`

        The member's email address; null if the account was deleted.

      - `name: string or null`

        The member's full name; null if not set or the account was deleted.

      - `user_id: string`

        Tagged ID of the user (`user_` prefix).

    - `BetaConnectorAPIActor object`

      The Admin API key that acted, identified by its ID.

      - `type: "api_actor"`

        Actor type. Always `api_actor`.

        default: api_actor

      - `api_key_id: string`

        Tagged ID of the API key (`apikey_` prefix).

  - `status: BetaConnectorRequestStatus`

    `pending` while any member is waiting for a decision; otherwise the most recent decision, `approved` or `denied`, whether made through this API or in claude.ai. It reports the requests, not whether the connector is enabled now.

    - `"approved"`

    - `"denied"`

    - `"pending"`

#### Errors

Any method can also return the general [HTTP errors](https://platform.claude.com/docs/en/api/errors?sdk=http).

Each code below is the value of `error.details.error_code` in the response body.

- `too_many_connector_requests` (HTTP status 400)

  There are more connector requests than this endpoint can read in one call, and retrying will not help. The message says which filter, if any, narrows the call.

#### Example

```bash
curl https://api.anthropic.com/v1/organizations/connector_requests/$DIRECTORY_CONNECTOR_ID \
    -H 'anthropic-version: 2026-10-21' \
    -H 'anthropic-beta: ce-connectors-2026-09-16' \
    -H "Authorization: Bearer $ANTHROPIC_API_KEY"
```

##### Response (200)

```json
{
  "blocked": true,
  "connector_id": "connector_id",
  "created_at": "2019-12-27T18:11:19.117Z",
  "directory_connector": {
    "id": "id",
    "description": "description",
    "directory_url": "directory_url",
    "name": "name",
    "type": "directory_connector",
    "url": "url"
  },
  "latest_requested_at": "2019-12-27T18:11:19.117Z",
  "resolution_id": "resolution_id",
  "resolved_at": "2019-12-27T18:11:19.117Z",
  "resolved_by": {
    "email_address": "email_address",
    "name": "name",
    "type": "user_actor",
    "user_id": "user_id"
  },
  "status": "approved",
  "type": "connector_request"
}
```

### Approve Connector Request

**POST** `/v1/organizations/connector_requests/{directory_connector_id}/approve`

Approve the organization's Connector Request for one directory connector: enable the
connector for the organization and approve every member waiting on it.

The connector is enabled exactly as when an owner enables it in claude.ai with no
options: under the listing's name and URL, without managed sign-in, and with no RBAC
Role assignment, so members whose role grants all connectors can use it at once. Every
waiting member is approved, with this key as `resolved_by` and one new `resolution_id`,
any Connector Request Block on the connector is removed, and the returned Connector
Request's `connector_id` is the enabled Connector's ID. If the organization already has
a Connector for the listing, nothing is created and the members are approved against it.

The call is accepted while the Connector Request is `pending` or `approved`. While it is
`approved` and the organization still has the Connector, the call enables nothing and
only removes any block. While it is `denied`, the call returns a `400` with error code
`connector_request_denied`, because enabling a connector with nobody waiting would
leave the status `denied`. Enable the connector in claude.ai's settings instead, or
remove any Connector Request Block and approve after a member asks again.

Some connectors cannot be enabled through this API while the organization has no
Connector for the listing, and return a `400`: one that needs input at enable time that
only claude.ai's settings can take (`connector_requires_setup`, whose `details.setup`
says which input), one the organization enabled earlier and has since removed
(`connector_previously_removed`), any connector while the organization must accept
legal terms each time it enables one (`legal_attestation_required`), and one that
cannot be enabled in claude.ai either (`connector_unavailable`). In the first three
cases an owner can enable the connector in claude.ai, which approves this request; in
the last, deny the request so that the members waiting on it are answered. Approvals
that enable a connector are also rate limited for each organization, beyond the Admin
API's request limits, and a `429` means nothing changed.

Approving is done in steps that each take effect on their own. A `503` means the call
may have stopped part of the way: a Connector it enabled stays enabled, members it
approved stay approved, and repeating the call finishes it. A `503` with error code
`block_not_removed` means that everything but removing the block was done. Repeat the
call, or delete the Connector Request Block, to finish.

**Accepted credentials:** an Admin API key with the `write:connector_requests` scope.

Every request must include the beta header `anthropic-beta: ce-connectors-2026-09-16`. A request without it returns `404`, exactly as if the endpoint did not exist. The Connectors API is in beta and is available to Claude Enterprise organizations only. It is not available to Claude Platform (Claude Console) organizations, or to organizations with HIPAA readiness enabled.

#### Path parameters

- `directory_connector_id: string`

  ID of the connector's listing in the connector directory (prefixed `mcpd_`), the same ID as `directory_connector.id` on Connector Requests and Connector Request Blocks.

#### Headers

- `"anthropic-beta": array of AnthropicBeta`

  This endpoint is in beta: requests must send `ce-connectors-2026-09-16` in this header.

  - `string`

  - `"computer-use-2024-10-22"`

  - `"computer-use-2025-01-24"`

  - `"output-128k-2025-02-19"`

  - `"mcp-client-2025-04-04"`

  - `"mcp-client-2025-11-20"`

  - `"dev-full-thinking-2025-05-14"`

  - `"interleaved-thinking-2025-05-14"`

  - `"code-execution-2025-05-22"`

  - `"context-1m-2025-08-07"`

  - `"context-management-2025-06-27"`

  - `"model-context-window-exceeded-2025-08-26"`

  - `"fast-mode-2026-02-01"`

  - `"output-300k-2026-03-24"`

  - `"user-profiles-2026-03-24"`

  - `"user-profiles-2026-08-18"`

  - `"user-profiles-2026-09-04"`

  - `"advisor-tool-2026-03-01"`

  - `"managed-agents-2026-04-01"`

  - `"dreaming-2026-04-21"`

  - `"thinking-token-count-2026-05-13"`

  - `"server-side-fallback-2026-06-01"`

  - `"server-side-fallback-2026-07-01"`

  - `"fallback-credit-2026-06-01"`

  - `"fallback-credit-2026-07-01"`

  - `"agent-memory-2026-07-22"`

  - `"mid-conversation-tool-changes-2026-07-01"`

  - `"compact-2026-01-12"`

  - `"computer-use-2025-11-24"`

  - `"mcp-tunnels-2026-06-22"`

  - `"structured-outputs-2025-11-13"`

  - `"task-budgets-2026-03-13"`

  - `"thinking-display-updates-2026-08-18"`

  - `"mid-conversation-output-config-2026-07-01"`

  - `"thinking-binding-controls-2026-08-01"`

  - `"mid-conversation-system-clear-at-2026-08-21"`

  - `"compact-2026-09-04"`

  - `"inline-tools-2026-09-15"`

  - `"mcp-client-2026-09-15"`

  - `"ce-plugins-2026-09-01"`

  - `"spend-limit-reads-2026-09-26"`

  - `"telemetry-destinations-2026-08-11"`

  - `"webhooks-2026-10-07"`

  - `"admin-user-sign-out-2026-10-08"`

  - `"message-threads-2026-08-12"`

  - `"analytics-usage-cost-2026-08-24"`

  - `"experimental-claude-tag-2026-10-21"`

  - `"admin-ip-allowlist-2026-10-22"`

  - `"ce-claude-code-managed-settings-2026-10-06"`

  - `"ce-connectors-2026-09-16"`

  - `"ce-project-tags-2026-10-09"`

  - `"efs-2026-10-01"`

  - `"google-managed-data-controls-2026-09-01"`

  - `"mcp-client-2026-11-21"`

  - `"platform-efs-attestation-2026-11-05"`

  - `"resumption-2026-10-08"`

  - `"thinking-display-titles-2026-12-01"`

  - `"user-profiles-billing-2026-10-01"`

#### Returns

- `BetaConnectorRequest object`

  The requests the organization's current members made for one directory connector,
  gathered into one object. It has no ID of its own and is addressed by
  `directory_connector.id`.

  - `type: "connector_request"`

    Object type. Always `connector_request`.

    default: connector_request

  - `blocked: boolean`

    Whether a Connector Request Block is set on the connector, so that members cannot ask for it.

  - `connector_id: string or null`

    ID of the organization's Connector for this listing (prefixed `mcpsrv_`), however it was added. null while the organization has none, including after it removed one.

  - `created_at: string`

    RFC 3339 datetime string: when the earliest of its current requesters asked.

    format: date-time

  - `directory_connector: BetaDirectoryConnector`

    The directory connector the members asked for.

    - `type: "directory_connector"`

      Object type. Always `directory_connector`.

      default: directory_connector

    - `id: string`

      Tagged ID of the directory listing (`mcpd_` prefix). The same for every organization; distinct from the `mcpsrv_` ID an organization's enabled connector has.

    - `description: string or null`

      The listing's one-line description; null when the listing gives none, or once delisted.

    - `directory_url: string or null`

      The listing's page in the connector directory on claude.ai; null when the listing has no page yet, or once delisted.

    - `name: string or null`

      The listing's display name as members see it; when the directory no longer lists the connector, the name it last gave it, or null.

    - `url: string or null`

      The origin (scheme://host[:port]) of the server's URL, never its path or query; null when the listing has no fixed URL (none, or one chosen at enable time), or once delisted.

  - `latest_requested_at: string`

    RFC 3339 datetime string: when a member most recently asked.

    format: date-time

  - `resolution_id: string or null`

    Identifies the decision that `status` reports (prefixed `rsln_`); the same on every requester that decision answered. null while `pending`, or when that decision was made before decisions had identifiers.

  - `resolved_at: string or null`

    RFC 3339 datetime string: when the decision that `status` reports was made; null while `pending`.

    format: date-time

  - `resolved_by: BetaConnectorRequestResolvedBy or null`

    Who made the decision that `status` reports: an `api_actor` for an Admin API key, named even after the key is deleted, or a `user_actor` for an owner in claude.ai. null while `pending`, when the deciding owner has left the organization or deleted their account, or when Anthropic enabled the connector.

    - `BetaConnectorUserActor object`

      A member of the organization, by identity only: their user ID, name and
      email address.

      - `type: "user_actor"`

        Actor type. Always `user_actor`.

        default: user_actor

      - `email_address: string or null`

        The member's email address; null if the account was deleted.

      - `name: string or null`

        The member's full name; null if not set or the account was deleted.

      - `user_id: string`

        Tagged ID of the user (`user_` prefix).

    - `BetaConnectorAPIActor object`

      The Admin API key that acted, identified by its ID.

      - `type: "api_actor"`

        Actor type. Always `api_actor`.

        default: api_actor

      - `api_key_id: string`

        Tagged ID of the API key (`apikey_` prefix).

  - `status: BetaConnectorRequestStatus`

    `pending` while any member is waiting for a decision; otherwise the most recent decision, `approved` or `denied`, whether made through this API or in claude.ai. It reports the requests, not whether the connector is enabled now.

    - `"approved"`

    - `"denied"`

    - `"pending"`

#### Errors

Any method can also return the general [HTTP errors](https://platform.claude.com/docs/en/api/errors?sdk=http).

Each code below is the value of `error.details.error_code` in the response body.

- `cmek_key_disabled` (HTTP status 400)

  The workspace's customer-managed encryption key is disabled or revoked. Re-enable the key, then retry.

- `connector_previously_removed` (HTTP status 400)

  The organization enabled this connector earlier and has since removed it, and only an owner in claude.ai can enable it again, which approves the Connector Request.

- `connector_request_denied` (HTTP status 400)

  The Connector Request was denied and no member is waiting on it, so it cannot be approved. Enable the connector in claude.ai's settings, or remove any Connector Request Block and approve after a member asks again.

- `connector_requires_setup` (HTTP status 400)

  Enabling the connector needs input that only claude.ai's settings can take, so it cannot be enabled through this API. An owner who enables it in claude.ai approves the Connector Request.

- `connector_unavailable` (HTTP status 400)

  The connector cannot be enabled for the organization, through this API or in claude.ai: for example, the connector directory no longer lists it or does not offer it to the organization. Deny the Connector Request so that the members waiting on it are answered.

- `legal_attestation_required` (HTTP status 400)

  The organization must accept legal terms each time it enables a connector, which only a signed-in owner can do, so the connector cannot be enabled through this API. An owner who enables it in claude.ai approves the Connector Request.

- `too_many_connector_requests` (HTTP status 400)

  There are more connector requests than this endpoint can read in one call, and retrying will not help. The message says which filter, if any, narrows the call.

- `sandbox_egress_restricted` (HTTP status 403)

  The request came from a Claude sandbox with restricted network access, which is not allowed to make this request. Send it from outside the sandbox, or from a sandbox with unrestricted network access.

- `block_not_removed` (HTTP status 503)

  The connector was enabled and the Connector Request approved, but its Connector Request Block could not be removed. Repeat the request, or delete the block, to finish.

#### Example

```bash
curl https://api.anthropic.com/v1/organizations/connector_requests/$DIRECTORY_CONNECTOR_ID/approve \
    -X POST \
    -H 'Content-Length: 0' \
    -H 'anthropic-version: 2026-10-21' \
    -H 'anthropic-beta: ce-connectors-2026-09-16' \
    -H "Authorization: Bearer $ANTHROPIC_API_KEY"
```

##### Response (200)

```json
{
  "blocked": true,
  "connector_id": "connector_id",
  "created_at": "2019-12-27T18:11:19.117Z",
  "directory_connector": {
    "id": "id",
    "description": "description",
    "directory_url": "directory_url",
    "name": "name",
    "type": "directory_connector",
    "url": "url"
  },
  "latest_requested_at": "2019-12-27T18:11:19.117Z",
  "resolution_id": "resolution_id",
  "resolved_at": "2019-12-27T18:11:19.117Z",
  "resolved_by": {
    "email_address": "email_address",
    "name": "name",
    "type": "user_actor",
    "user_id": "user_id"
  },
  "status": "approved",
  "type": "connector_request"
}
```

### Deny Connector Request

**POST** `/v1/organizations/connector_requests/{directory_connector_id}/deny`

Deny the organization's Connector Request for one directory connector: every member
waiting on it is denied, and with `block` the connector is also blocked, so that
members can no longer ask for it.

The denial uses this key as `resolved_by` and one new `resolution_id`. Members are not
emailed, and claude.ai shows them the outcome. The call is also accepted as a retry
while the Connector Request is `denied`, and then sets the block if `block` is true
and no block is set yet. While the Connector Request is `approved`, the call returns a `400`
with error code `connector_request_approved`. Set a Connector Request Block instead if
members should not be able to ask for the connector again.

Denying is done in steps that each take effect on their own. A `503` means the call may
have stopped part of the way: members it denied stay denied, and repeating the call
finishes it. A `503` with error code `block_not_recorded` means that the members were
denied but the block was not recorded. Repeat the call to finish.

**Accepted credentials:** an Admin API key with the `write:connector_requests` scope.

Every request must include the beta header `anthropic-beta: ce-connectors-2026-09-16`. A request without it returns `404`, exactly as if the endpoint did not exist. The Connectors API is in beta and is available to Claude Enterprise organizations only. It is not available to Claude Platform (Claude Console) organizations, or to organizations with HIPAA readiness enabled.

#### Path parameters

- `directory_connector_id: string`

  ID of the connector's listing in the connector directory (prefixed `mcpd_`), the same ID as `directory_connector.id` on Connector Requests and Connector Request Blocks.

#### Headers

- `"anthropic-beta": array of AnthropicBeta`

  This endpoint is in beta: requests must send `ce-connectors-2026-09-16` in this header.

  - `string`

  - `"computer-use-2024-10-22"`

  - `"computer-use-2025-01-24"`

  - `"output-128k-2025-02-19"`

  - `"mcp-client-2025-04-04"`

  - `"mcp-client-2025-11-20"`

  - `"dev-full-thinking-2025-05-14"`

  - `"interleaved-thinking-2025-05-14"`

  - `"code-execution-2025-05-22"`

  - `"context-1m-2025-08-07"`

  - `"context-management-2025-06-27"`

  - `"model-context-window-exceeded-2025-08-26"`

  - `"fast-mode-2026-02-01"`

  - `"output-300k-2026-03-24"`

  - `"user-profiles-2026-03-24"`

  - `"user-profiles-2026-08-18"`

  - `"user-profiles-2026-09-04"`

  - `"advisor-tool-2026-03-01"`

  - `"managed-agents-2026-04-01"`

  - `"dreaming-2026-04-21"`

  - `"thinking-token-count-2026-05-13"`

  - `"server-side-fallback-2026-06-01"`

  - `"server-side-fallback-2026-07-01"`

  - `"fallback-credit-2026-06-01"`

  - `"fallback-credit-2026-07-01"`

  - `"agent-memory-2026-07-22"`

  - `"mid-conversation-tool-changes-2026-07-01"`

  - `"compact-2026-01-12"`

  - `"computer-use-2025-11-24"`

  - `"mcp-tunnels-2026-06-22"`

  - `"structured-outputs-2025-11-13"`

  - `"task-budgets-2026-03-13"`

  - `"thinking-display-updates-2026-08-18"`

  - `"mid-conversation-output-config-2026-07-01"`

  - `"thinking-binding-controls-2026-08-01"`

  - `"mid-conversation-system-clear-at-2026-08-21"`

  - `"compact-2026-09-04"`

  - `"inline-tools-2026-09-15"`

  - `"mcp-client-2026-09-15"`

  - `"ce-plugins-2026-09-01"`

  - `"spend-limit-reads-2026-09-26"`

  - `"telemetry-destinations-2026-08-11"`

  - `"webhooks-2026-10-07"`

  - `"admin-user-sign-out-2026-10-08"`

  - `"message-threads-2026-08-12"`

  - `"analytics-usage-cost-2026-08-24"`

  - `"experimental-claude-tag-2026-10-21"`

  - `"admin-ip-allowlist-2026-10-22"`

  - `"ce-claude-code-managed-settings-2026-10-06"`

  - `"ce-connectors-2026-09-16"`

  - `"ce-project-tags-2026-10-09"`

  - `"efs-2026-10-01"`

  - `"google-managed-data-controls-2026-09-01"`

  - `"mcp-client-2026-11-21"`

  - `"platform-efs-attestation-2026-11-05"`

  - `"resumption-2026-10-08"`

  - `"thinking-display-titles-2026-12-01"`

  - `"user-profiles-billing-2026-10-01"`

#### Body parameters

- `block: optional boolean`

  Also set a Connector Request Block on the connector, so that members can no longer ask for it. Defaults to `false`.

#### Returns

- `BetaConnectorRequest object`

  The requests the organization's current members made for one directory connector,
  gathered into one object. It has no ID of its own and is addressed by
  `directory_connector.id`.

  - `type: "connector_request"`

    Object type. Always `connector_request`.

    default: connector_request

  - `blocked: boolean`

    Whether a Connector Request Block is set on the connector, so that members cannot ask for it.

  - `connector_id: string or null`

    ID of the organization's Connector for this listing (prefixed `mcpsrv_`), however it was added. null while the organization has none, including after it removed one.

  - `created_at: string`

    RFC 3339 datetime string: when the earliest of its current requesters asked.

    format: date-time

  - `directory_connector: BetaDirectoryConnector`

    The directory connector the members asked for.

    - `type: "directory_connector"`

      Object type. Always `directory_connector`.

      default: directory_connector

    - `id: string`

      Tagged ID of the directory listing (`mcpd_` prefix). The same for every organization; distinct from the `mcpsrv_` ID an organization's enabled connector has.

    - `description: string or null`

      The listing's one-line description; null when the listing gives none, or once delisted.

    - `directory_url: string or null`

      The listing's page in the connector directory on claude.ai; null when the listing has no page yet, or once delisted.

    - `name: string or null`

      The listing's display name as members see it; when the directory no longer lists the connector, the name it last gave it, or null.

    - `url: string or null`

      The origin (scheme://host[:port]) of the server's URL, never its path or query; null when the listing has no fixed URL (none, or one chosen at enable time), or once delisted.

  - `latest_requested_at: string`

    RFC 3339 datetime string: when a member most recently asked.

    format: date-time

  - `resolution_id: string or null`

    Identifies the decision that `status` reports (prefixed `rsln_`); the same on every requester that decision answered. null while `pending`, or when that decision was made before decisions had identifiers.

  - `resolved_at: string or null`

    RFC 3339 datetime string: when the decision that `status` reports was made; null while `pending`.

    format: date-time

  - `resolved_by: BetaConnectorRequestResolvedBy or null`

    Who made the decision that `status` reports: an `api_actor` for an Admin API key, named even after the key is deleted, or a `user_actor` for an owner in claude.ai. null while `pending`, when the deciding owner has left the organization or deleted their account, or when Anthropic enabled the connector.

    - `BetaConnectorUserActor object`

      A member of the organization, by identity only: their user ID, name and
      email address.

      - `type: "user_actor"`

        Actor type. Always `user_actor`.

        default: user_actor

      - `email_address: string or null`

        The member's email address; null if the account was deleted.

      - `name: string or null`

        The member's full name; null if not set or the account was deleted.

      - `user_id: string`

        Tagged ID of the user (`user_` prefix).

    - `BetaConnectorAPIActor object`

      The Admin API key that acted, identified by its ID.

      - `type: "api_actor"`

        Actor type. Always `api_actor`.

        default: api_actor

      - `api_key_id: string`

        Tagged ID of the API key (`apikey_` prefix).

  - `status: BetaConnectorRequestStatus`

    `pending` while any member is waiting for a decision; otherwise the most recent decision, `approved` or `denied`, whether made through this API or in claude.ai. It reports the requests, not whether the connector is enabled now.

    - `"approved"`

    - `"denied"`

    - `"pending"`

#### Errors

Any method can also return the general [HTTP errors](https://platform.claude.com/docs/en/api/errors?sdk=http).

Each code below is the value of `error.details.error_code` in the response body.

- `connector_request_approved` (HTTP status 400)

  The Connector Request is already approved and no member is waiting on it, so it cannot be denied. Set a Connector Request Block if members should not be able to ask for the connector again.

- `too_many_connector_requests` (HTTP status 400)

  There are more connector requests than this endpoint can read in one call, and retrying will not help. The message says which filter, if any, narrows the call.

- `sandbox_egress_restricted` (HTTP status 403)

  The request came from a Claude sandbox with restricted network access, which is not allowed to make this request. Send it from outside the sandbox, or from a sandbox with unrestricted network access.

- `block_not_recorded` (HTTP status 503)

  The members waiting on the connector were denied, but the Connector Request Block could not be recorded. Repeat the request to finish.

#### Example

```bash
curl https://api.anthropic.com/v1/organizations/connector_requests/$DIRECTORY_CONNECTOR_ID/deny \
    -X POST \
    -H 'anthropic-version: 2026-10-21' \
    -H 'anthropic-beta: ce-connectors-2026-09-16' \
    -H "Authorization: Bearer $ANTHROPIC_API_KEY"
```

##### Response (200)

```json
{
  "blocked": true,
  "connector_id": "connector_id",
  "created_at": "2019-12-27T18:11:19.117Z",
  "directory_connector": {
    "id": "id",
    "description": "description",
    "directory_url": "directory_url",
    "name": "name",
    "type": "directory_connector",
    "url": "url"
  },
  "latest_requested_at": "2019-12-27T18:11:19.117Z",
  "resolution_id": "resolution_id",
  "resolved_at": "2019-12-27T18:11:19.117Z",
  "resolved_by": {
    "email_address": "email_address",
    "name": "name",
    "type": "user_actor",
    "user_id": "user_id"
  },
  "status": "approved",
  "type": "connector_request"
}
```

## Organization › Connector Requests › Requesters

### List Connector Request Requesters

**GET** `/v1/organizations/connector_requests/{directory_connector_id}/requesters`

List the members who asked for one directory connector, one entry per request, newest
first.

A member who asked again after a decision has one entry per request, and only current
members' requests are listed. The entries that one decision answered share its
`resolution_id`, so filter by `resolution_ids[]` to list the members one decision
answered. Returns `404` when no current member of the organization has asked for the
connector.

**Accepted credentials:** an Admin API key with the `read:connectors` or `read:org_audit` scope, or a Compliance Access Key with the `read:compliance_org_data` scope. That scope is accepted only while the Compliance API is enabled.

Every request must include the beta header `anthropic-beta: ce-connectors-2026-09-16`. A request without it returns `404`, exactly as if the endpoint did not exist. The Connectors API is in beta and is available to Claude Enterprise organizations only. It is not available to Claude Platform (Claude Console) organizations, or to organizations with HIPAA readiness enabled.

#### Path parameters

- `directory_connector_id: string`

  ID of the connector's listing in the connector directory (prefixed `mcpd_`), the same ID as `directory_connector.id` on Connector Requests and Connector Request Blocks.

#### Query parameters

- `"actor_ids[]": optional array of string`

  Only these members' requests (user IDs, prefixed `user_`); at most 100.

- `limit: optional number`

  Page size; default 20, max 100.

  default: 20, minimum: 1, maximum: 100

- `organization_id: optional string`

  For a `read:compliance_org_data` or `read:org_audit` key created for all of a parent organization's linked organizations: a child organization of that parent to read instead of the organization the key was created in, given as the organization's UUID or its `org_`-prefixed ID. A value that is neither returns a 400; an organization that is not a child of the key's parent, or where the Connectors API is not available, returns a 404. Any other key may pass only its own organization's ID here; another organization returns a 404. A key with no organization of its own must always pass `organization_id`.

- `page: optional string`

  Opaque cursor from a previous response's `next_page`.

- `"resolution_ids[]": optional array of string`

  Only the requests these decisions answered (`resolution_id` values, prefixed `rsln_`); at most 100.

- `"status[]": optional array of BetaConnectorRequestStatus`

  Only requests with these statuses. Omit for all.

  - `"approved"`

  - `"denied"`

  - `"pending"`

#### Headers

- `"anthropic-beta": array of AnthropicBeta`

  This endpoint is in beta: requests must send `ce-connectors-2026-09-16` in this header.

  - `string`

  - `"computer-use-2024-10-22"`

  - `"computer-use-2025-01-24"`

  - `"output-128k-2025-02-19"`

  - `"mcp-client-2025-04-04"`

  - `"mcp-client-2025-11-20"`

  - `"dev-full-thinking-2025-05-14"`

  - `"interleaved-thinking-2025-05-14"`

  - `"code-execution-2025-05-22"`

  - `"context-1m-2025-08-07"`

  - `"context-management-2025-06-27"`

  - `"model-context-window-exceeded-2025-08-26"`

  - `"fast-mode-2026-02-01"`

  - `"output-300k-2026-03-24"`

  - `"user-profiles-2026-03-24"`

  - `"user-profiles-2026-08-18"`

  - `"user-profiles-2026-09-04"`

  - `"advisor-tool-2026-03-01"`

  - `"managed-agents-2026-04-01"`

  - `"dreaming-2026-04-21"`

  - `"thinking-token-count-2026-05-13"`

  - `"server-side-fallback-2026-06-01"`

  - `"server-side-fallback-2026-07-01"`

  - `"fallback-credit-2026-06-01"`

  - `"fallback-credit-2026-07-01"`

  - `"agent-memory-2026-07-22"`

  - `"mid-conversation-tool-changes-2026-07-01"`

  - `"compact-2026-01-12"`

  - `"computer-use-2025-11-24"`

  - `"mcp-tunnels-2026-06-22"`

  - `"structured-outputs-2025-11-13"`

  - `"task-budgets-2026-03-13"`

  - `"thinking-display-updates-2026-08-18"`

  - `"mid-conversation-output-config-2026-07-01"`

  - `"thinking-binding-controls-2026-08-01"`

  - `"mid-conversation-system-clear-at-2026-08-21"`

  - `"compact-2026-09-04"`

  - `"inline-tools-2026-09-15"`

  - `"mcp-client-2026-09-15"`

  - `"ce-plugins-2026-09-01"`

  - `"spend-limit-reads-2026-09-26"`

  - `"telemetry-destinations-2026-08-11"`

  - `"webhooks-2026-10-07"`

  - `"admin-user-sign-out-2026-10-08"`

  - `"message-threads-2026-08-12"`

  - `"analytics-usage-cost-2026-08-24"`

  - `"experimental-claude-tag-2026-10-21"`

  - `"admin-ip-allowlist-2026-10-22"`

  - `"ce-claude-code-managed-settings-2026-10-06"`

  - `"ce-connectors-2026-09-16"`

  - `"ce-project-tags-2026-10-09"`

  - `"efs-2026-10-01"`

  - `"google-managed-data-controls-2026-09-01"`

  - `"mcp-client-2026-11-21"`

  - `"platform-efs-attestation-2026-11-05"`

  - `"resumption-2026-10-08"`

  - `"thinking-display-titles-2026-12-01"`

  - `"user-profiles-billing-2026-10-01"`

#### Returns

- `data: array of BetaConnectorRequestRequester`

  - `type: "connector_request_requester"`

    Object type. Always `connector_request_requester`.

    default: connector_request_requester

  - `actor: BetaConnectorUserActor or BetaConnectorAPIActor`

    The member who asked, as a `user_actor`.

    - `BetaConnectorUserActor object`

      A member of the organization, by identity only: their user ID, name and
      email address.

      - `type: "user_actor"`

        Actor type. Always `user_actor`.

        default: user_actor

      - `email_address: string or null`

        The member's email address; null if the account was deleted.

      - `name: string or null`

        The member's full name; null if not set or the account was deleted.

      - `user_id: string`

        Tagged ID of the user (`user_` prefix).

    - `BetaConnectorAPIActor object`

      The Admin API key that acted, identified by its ID.

      - `type: "api_actor"`

        Actor type. Always `api_actor`.

        default: api_actor

      - `api_key_id: string`

        Tagged ID of the API key (`apikey_` prefix).

  - `created_at: string`

    RFC 3339 datetime string: when the member asked.

    format: date-time

  - `directory_connector_id: string`

    The Connector Request this entry belongs to: the directory connector's ID (prefixed `mcpd_`).

  - `resolution_id: string or null`

    Identifies the decision that answered this request (prefixed `rsln_`), as on a Connector Request's `resolution_id`, and null in the same cases.

  - `resolved_at: string or null`

    RFC 3339 datetime string: when this request was decided; null while `pending`.

    format: date-time

  - `resolved_by: BetaConnectorRequestResolvedBy or null`

    Who decided this request, as on a Connector Request's `resolved_by`, and null in the same cases.

    - `BetaConnectorUserActor object`

      A member of the organization, by identity only: their user ID, name and
      email address.

    - `BetaConnectorAPIActor object`

      The Admin API key that acted, identified by its ID.

  - `status: BetaConnectorRequestStatus`

    `pending` until this request is decided, then `approved` or `denied`.

    - `"approved"`

    - `"denied"`

    - `"pending"`

- `next_page: string or null`

  Token to provide in as `page` in the subsequent request to retrieve the next page of data.

#### Errors

Any method can also return the general [HTTP errors](https://platform.claude.com/docs/en/api/errors?sdk=http).

Each code below is the value of `error.details.error_code` in the response body.

- `too_many_connector_requests` (HTTP status 400)

  There are more connector requests than this endpoint can read in one call, and retrying will not help. The message says which filter, if any, narrows the call.

#### Example

```bash
curl https://api.anthropic.com/v1/organizations/connector_requests/$DIRECTORY_CONNECTOR_ID/requesters \
    -H 'anthropic-version: 2026-10-21' \
    -H 'anthropic-beta: ce-connectors-2026-09-16' \
    -H "Authorization: Bearer $ANTHROPIC_API_KEY"
```

##### Response (200)

```json
{
  "data": [
    {
      "actor": {
        "email_address": "email_address",
        "name": "name",
        "type": "user_actor",
        "user_id": "user_id"
      },
      "created_at": "2019-12-27T18:11:19.117Z",
      "directory_connector_id": "directory_connector_id",
      "resolution_id": "resolution_id",
      "resolved_at": "2019-12-27T18:11:19.117Z",
      "resolved_by": {
        "email_address": "email_address",
        "name": "name",
        "type": "user_actor",
        "user_id": "user_id"
      },
      "status": "approved",
      "type": "connector_request_requester"
    }
  ],
  "next_page": "next_page"
}
```

## Organization › Connector Request Blocks

### List Connector Request Blocks

**GET** `/v1/organizations/connector_request_blocks`

List the organization's Connector Request Blocks, the most recently set first.

A Connector Request Block stops the organization's members from asking for one directory
connector in claude.ai. It is identified by `directory_connector.id` and has no ID of
its own. A block is set with the Set Connector Request Block endpoint, by denying a
Connector Request with `block`, or by an owner who declines the connector with a block
in claude.ai, and it does not expire. It is removed with the Delete Connector Request
Block endpoint, by approving the connector's Connector Request, or when an owner enables
the connector in claude.ai. A block can exist for a connector that nobody asked for,
and is independent of a Connector Request's `status`.

**Accepted credentials:** an Admin API key with the `read:connectors` or `read:org_audit` scope, or a Compliance Access Key with the `read:compliance_org_data` scope. That scope is accepted only while the Compliance API is enabled.

Every request must include the beta header `anthropic-beta: ce-connectors-2026-09-16`. A request without it returns `404`, exactly as if the endpoint did not exist. The Connectors API is in beta and is available to Claude Enterprise organizations only. It is not available to Claude Platform (Claude Console) organizations, or to organizations with HIPAA readiness enabled.

#### Query parameters

- `limit: optional number`

  Page size; default 20, max 1000.

  default: 20, minimum: 1, maximum: 1000

- `organization_id: optional string`

  For a `read:compliance_org_data` or `read:org_audit` key created for all of a parent organization's linked organizations: a child organization of that parent to read instead of the organization the key was created in, given as the organization's UUID or its `org_`-prefixed ID. A value that is neither returns a 400; an organization that is not a child of the key's parent, or where the Connectors API is not available, returns a 404. Any other key may pass only its own organization's ID here; another organization returns a 404. A key with no organization of its own must always pass `organization_id`.

- `page: optional string`

  Opaque cursor from a previous response's `next_page`.

#### Headers

- `"anthropic-beta": array of AnthropicBeta`

  This endpoint is in beta: requests must send `ce-connectors-2026-09-16` in this header.

  - `string`

  - `"computer-use-2024-10-22"`

  - `"computer-use-2025-01-24"`

  - `"output-128k-2025-02-19"`

  - `"mcp-client-2025-04-04"`

  - `"mcp-client-2025-11-20"`

  - `"dev-full-thinking-2025-05-14"`

  - `"interleaved-thinking-2025-05-14"`

  - `"code-execution-2025-05-22"`

  - `"context-1m-2025-08-07"`

  - `"context-management-2025-06-27"`

  - `"model-context-window-exceeded-2025-08-26"`

  - `"fast-mode-2026-02-01"`

  - `"output-300k-2026-03-24"`

  - `"user-profiles-2026-03-24"`

  - `"user-profiles-2026-08-18"`

  - `"user-profiles-2026-09-04"`

  - `"advisor-tool-2026-03-01"`

  - `"managed-agents-2026-04-01"`

  - `"dreaming-2026-04-21"`

  - `"thinking-token-count-2026-05-13"`

  - `"server-side-fallback-2026-06-01"`

  - `"server-side-fallback-2026-07-01"`

  - `"fallback-credit-2026-06-01"`

  - `"fallback-credit-2026-07-01"`

  - `"agent-memory-2026-07-22"`

  - `"mid-conversation-tool-changes-2026-07-01"`

  - `"compact-2026-01-12"`

  - `"computer-use-2025-11-24"`

  - `"mcp-tunnels-2026-06-22"`

  - `"structured-outputs-2025-11-13"`

  - `"task-budgets-2026-03-13"`

  - `"thinking-display-updates-2026-08-18"`

  - `"mid-conversation-output-config-2026-07-01"`

  - `"thinking-binding-controls-2026-08-01"`

  - `"mid-conversation-system-clear-at-2026-08-21"`

  - `"compact-2026-09-04"`

  - `"inline-tools-2026-09-15"`

  - `"mcp-client-2026-09-15"`

  - `"ce-plugins-2026-09-01"`

  - `"spend-limit-reads-2026-09-26"`

  - `"telemetry-destinations-2026-08-11"`

  - `"webhooks-2026-10-07"`

  - `"admin-user-sign-out-2026-10-08"`

  - `"message-threads-2026-08-12"`

  - `"analytics-usage-cost-2026-08-24"`

  - `"experimental-claude-tag-2026-10-21"`

  - `"admin-ip-allowlist-2026-10-22"`

  - `"ce-claude-code-managed-settings-2026-10-06"`

  - `"ce-connectors-2026-09-16"`

  - `"ce-project-tags-2026-10-09"`

  - `"efs-2026-10-01"`

  - `"google-managed-data-controls-2026-09-01"`

  - `"mcp-client-2026-11-21"`

  - `"platform-efs-attestation-2026-11-05"`

  - `"resumption-2026-10-08"`

  - `"thinking-display-titles-2026-12-01"`

  - `"user-profiles-billing-2026-10-01"`

#### Returns

- `data: array of BetaConnectorRequestBlock`

  - `type: "connector_request_block"`

    Object type. Always `connector_request_block`.

    default: connector_request_block

  - `created_at: string`

    RFC 3339 datetime string: when the block was last set. Setting a block through this API when one is already present does not change it, and an owner who declines the connector with a block again in claude.ai moves it.

    format: date-time

  - `directory_connector: BetaDirectoryConnector`

    The blocked directory connector. When the connector directory does not show the listing to the organization, only `id` is set.

    - `type: "directory_connector"`

      Object type. Always `directory_connector`.

      default: directory_connector

    - `id: string`

      Tagged ID of the directory listing (`mcpd_` prefix). The same for every organization; distinct from the `mcpsrv_` ID an organization's enabled connector has.

    - `description: string or null`

      The listing's one-line description; null when the listing gives none, or once delisted.

    - `directory_url: string or null`

      The listing's page in the connector directory on claude.ai; null when the listing has no page yet, or once delisted.

    - `name: string or null`

      The listing's display name as members see it; when the directory no longer lists the connector, the name it last gave it, or null.

    - `url: string or null`

      The origin (scheme://host[:port]) of the server's URL, never its path or query; null when the listing has no fixed URL (none, or one chosen at enable time), or once delisted.

- `next_page: string or null`

  Token to provide in as `page` in the subsequent request to retrieve the next page of data.

#### Example

```bash
curl https://api.anthropic.com/v1/organizations/connector_request_blocks \
    -H 'anthropic-version: 2026-10-21' \
    -H 'anthropic-beta: ce-connectors-2026-09-16' \
    -H "Authorization: Bearer $ANTHROPIC_API_KEY"
```

##### Response (200)

```json
{
  "data": [
    {
      "created_at": "2019-12-27T18:11:19.117Z",
      "directory_connector": {
        "id": "id",
        "description": "description",
        "directory_url": "directory_url",
        "name": "name",
        "type": "directory_connector",
        "url": "url"
      },
      "type": "connector_request_block"
    }
  ],
  "next_page": "next_page"
}
```

### Get Connector Request Block

**GET** `/v1/organizations/connector_request_blocks/{directory_connector_id}`

Retrieve the organization's Connector Request Block for one directory connector.

Returns `404` when the connector is not blocked.

**Accepted credentials:** an Admin API key with the `read:connectors` or `read:org_audit` scope, or a Compliance Access Key with the `read:compliance_org_data` scope. That scope is accepted only while the Compliance API is enabled.

Every request must include the beta header `anthropic-beta: ce-connectors-2026-09-16`. A request without it returns `404`, exactly as if the endpoint did not exist. The Connectors API is in beta and is available to Claude Enterprise organizations only. It is not available to Claude Platform (Claude Console) organizations, or to organizations with HIPAA readiness enabled.

#### Path parameters

- `directory_connector_id: string`

  ID of the connector's listing in the connector directory (prefixed `mcpd_`), the same ID as `directory_connector.id` on Connector Requests and Connector Request Blocks.

#### Query parameters

- `organization_id: optional string`

  For a `read:compliance_org_data` or `read:org_audit` key created for all of a parent organization's linked organizations: a child organization of that parent to read instead of the organization the key was created in, given as the organization's UUID or its `org_`-prefixed ID. A value that is neither returns a 400; an organization that is not a child of the key's parent, or where the Connectors API is not available, returns a 404. Any other key may pass only its own organization's ID here; another organization returns a 404. A key with no organization of its own must always pass `organization_id`.

#### Headers

- `"anthropic-beta": array of AnthropicBeta`

  This endpoint is in beta: requests must send `ce-connectors-2026-09-16` in this header.

  - `string`

  - `"computer-use-2024-10-22"`

  - `"computer-use-2025-01-24"`

  - `"output-128k-2025-02-19"`

  - `"mcp-client-2025-04-04"`

  - `"mcp-client-2025-11-20"`

  - `"dev-full-thinking-2025-05-14"`

  - `"interleaved-thinking-2025-05-14"`

  - `"code-execution-2025-05-22"`

  - `"context-1m-2025-08-07"`

  - `"context-management-2025-06-27"`

  - `"model-context-window-exceeded-2025-08-26"`

  - `"fast-mode-2026-02-01"`

  - `"output-300k-2026-03-24"`

  - `"user-profiles-2026-03-24"`

  - `"user-profiles-2026-08-18"`

  - `"user-profiles-2026-09-04"`

  - `"advisor-tool-2026-03-01"`

  - `"managed-agents-2026-04-01"`

  - `"dreaming-2026-04-21"`

  - `"thinking-token-count-2026-05-13"`

  - `"server-side-fallback-2026-06-01"`

  - `"server-side-fallback-2026-07-01"`

  - `"fallback-credit-2026-06-01"`

  - `"fallback-credit-2026-07-01"`

  - `"agent-memory-2026-07-22"`

  - `"mid-conversation-tool-changes-2026-07-01"`

  - `"compact-2026-01-12"`

  - `"computer-use-2025-11-24"`

  - `"mcp-tunnels-2026-06-22"`

  - `"structured-outputs-2025-11-13"`

  - `"task-budgets-2026-03-13"`

  - `"thinking-display-updates-2026-08-18"`

  - `"mid-conversation-output-config-2026-07-01"`

  - `"thinking-binding-controls-2026-08-01"`

  - `"mid-conversation-system-clear-at-2026-08-21"`

  - `"compact-2026-09-04"`

  - `"inline-tools-2026-09-15"`

  - `"mcp-client-2026-09-15"`

  - `"ce-plugins-2026-09-01"`

  - `"spend-limit-reads-2026-09-26"`

  - `"telemetry-destinations-2026-08-11"`

  - `"webhooks-2026-10-07"`

  - `"admin-user-sign-out-2026-10-08"`

  - `"message-threads-2026-08-12"`

  - `"analytics-usage-cost-2026-08-24"`

  - `"experimental-claude-tag-2026-10-21"`

  - `"admin-ip-allowlist-2026-10-22"`

  - `"ce-claude-code-managed-settings-2026-10-06"`

  - `"ce-connectors-2026-09-16"`

  - `"ce-project-tags-2026-10-09"`

  - `"efs-2026-10-01"`

  - `"google-managed-data-controls-2026-09-01"`

  - `"mcp-client-2026-11-21"`

  - `"platform-efs-attestation-2026-11-05"`

  - `"resumption-2026-10-08"`

  - `"thinking-display-titles-2026-12-01"`

  - `"user-profiles-billing-2026-10-01"`

#### Returns

- `BetaConnectorRequestBlock object`

  Stops the organization's members from asking for one directory connector. It has
  no ID of its own and is addressed by `directory_connector.id`.

  - `type: "connector_request_block"`

    Object type. Always `connector_request_block`.

    default: connector_request_block

  - `created_at: string`

    RFC 3339 datetime string: when the block was last set. Setting a block through this API when one is already present does not change it, and an owner who declines the connector with a block again in claude.ai moves it.

    format: date-time

  - `directory_connector: BetaDirectoryConnector`

    The blocked directory connector. When the connector directory does not show the listing to the organization, only `id` is set.

    - `type: "directory_connector"`

      Object type. Always `directory_connector`.

      default: directory_connector

    - `id: string`

      Tagged ID of the directory listing (`mcpd_` prefix). The same for every organization; distinct from the `mcpsrv_` ID an organization's enabled connector has.

    - `description: string or null`

      The listing's one-line description; null when the listing gives none, or once delisted.

    - `directory_url: string or null`

      The listing's page in the connector directory on claude.ai; null when the listing has no page yet, or once delisted.

    - `name: string or null`

      The listing's display name as members see it; when the directory no longer lists the connector, the name it last gave it, or null.

    - `url: string or null`

      The origin (scheme://host[:port]) of the server's URL, never its path or query; null when the listing has no fixed URL (none, or one chosen at enable time), or once delisted.

#### Example

```bash
curl https://api.anthropic.com/v1/organizations/connector_request_blocks/$DIRECTORY_CONNECTOR_ID \
    -H 'anthropic-version: 2026-10-21' \
    -H 'anthropic-beta: ce-connectors-2026-09-16' \
    -H "Authorization: Bearer $ANTHROPIC_API_KEY"
```

##### Response (200)

```json
{
  "created_at": "2019-12-27T18:11:19.117Z",
  "directory_connector": {
    "id": "id",
    "description": "description",
    "directory_url": "directory_url",
    "name": "name",
    "type": "directory_connector",
    "url": "url"
  },
  "type": "connector_request_block"
}
```

### Set Connector Request Block

**POST** `/v1/organizations/connector_request_blocks/{directory_connector_id}`

Block one directory connector for the organization, whether or not any member asked
for it.

Members can no longer ask for the connector, and every member waiting on it is denied,
as the Deny Connector Request endpoint does. The block is set whatever the Connector
Request's `status`. A block that is already present is left as it is and returned. Only
a connector that the connector directory lists and shows to the organization can be
blocked with this endpoint, and any other returns `404`. To block one that it no longer
shows, deny its Connector Request with `block`. A block on a connector that the
organization has enabled takes effect once the connector is removed.

Setting a block is done in steps that each take effect on their own. A `503` means the
call may have stopped part of the way: members it denied stay denied, no block was
recorded, and repeating the call finishes it. A `503` with error code
`block_not_recorded` means that every waiting member was denied but the block was not
recorded. Repeat the call to finish. If the directory has stopped showing the
connector meanwhile, the repeat returns `404`, and denying its Connector Request with
`block` sets the block instead.

**Accepted credentials:** an Admin API key with the `write:connector_requests` scope.

Every request must include the beta header `anthropic-beta: ce-connectors-2026-09-16`. A request without it returns `404`, exactly as if the endpoint did not exist. The Connectors API is in beta and is available to Claude Enterprise organizations only. It is not available to Claude Platform (Claude Console) organizations, or to organizations with HIPAA readiness enabled.

#### Path parameters

- `directory_connector_id: string`

  ID of the connector's listing in the connector directory (prefixed `mcpd_`), the same ID as `directory_connector.id` on Connector Requests and Connector Request Blocks.

#### Headers

- `"anthropic-beta": array of AnthropicBeta`

  This endpoint is in beta: requests must send `ce-connectors-2026-09-16` in this header.

  - `string`

  - `"computer-use-2024-10-22"`

  - `"computer-use-2025-01-24"`

  - `"output-128k-2025-02-19"`

  - `"mcp-client-2025-04-04"`

  - `"mcp-client-2025-11-20"`

  - `"dev-full-thinking-2025-05-14"`

  - `"interleaved-thinking-2025-05-14"`

  - `"code-execution-2025-05-22"`

  - `"context-1m-2025-08-07"`

  - `"context-management-2025-06-27"`

  - `"model-context-window-exceeded-2025-08-26"`

  - `"fast-mode-2026-02-01"`

  - `"output-300k-2026-03-24"`

  - `"user-profiles-2026-03-24"`

  - `"user-profiles-2026-08-18"`

  - `"user-profiles-2026-09-04"`

  - `"advisor-tool-2026-03-01"`

  - `"managed-agents-2026-04-01"`

  - `"dreaming-2026-04-21"`

  - `"thinking-token-count-2026-05-13"`

  - `"server-side-fallback-2026-06-01"`

  - `"server-side-fallback-2026-07-01"`

  - `"fallback-credit-2026-06-01"`

  - `"fallback-credit-2026-07-01"`

  - `"agent-memory-2026-07-22"`

  - `"mid-conversation-tool-changes-2026-07-01"`

  - `"compact-2026-01-12"`

  - `"computer-use-2025-11-24"`

  - `"mcp-tunnels-2026-06-22"`

  - `"structured-outputs-2025-11-13"`

  - `"task-budgets-2026-03-13"`

  - `"thinking-display-updates-2026-08-18"`

  - `"mid-conversation-output-config-2026-07-01"`

  - `"thinking-binding-controls-2026-08-01"`

  - `"mid-conversation-system-clear-at-2026-08-21"`

  - `"compact-2026-09-04"`

  - `"inline-tools-2026-09-15"`

  - `"mcp-client-2026-09-15"`

  - `"ce-plugins-2026-09-01"`

  - `"spend-limit-reads-2026-09-26"`

  - `"telemetry-destinations-2026-08-11"`

  - `"webhooks-2026-10-07"`

  - `"admin-user-sign-out-2026-10-08"`

  - `"message-threads-2026-08-12"`

  - `"analytics-usage-cost-2026-08-24"`

  - `"experimental-claude-tag-2026-10-21"`

  - `"admin-ip-allowlist-2026-10-22"`

  - `"ce-claude-code-managed-settings-2026-10-06"`

  - `"ce-connectors-2026-09-16"`

  - `"ce-project-tags-2026-10-09"`

  - `"efs-2026-10-01"`

  - `"google-managed-data-controls-2026-09-01"`

  - `"mcp-client-2026-11-21"`

  - `"platform-efs-attestation-2026-11-05"`

  - `"resumption-2026-10-08"`

  - `"thinking-display-titles-2026-12-01"`

  - `"user-profiles-billing-2026-10-01"`

#### Returns

- `BetaConnectorRequestBlock object`

  Stops the organization's members from asking for one directory connector. It has
  no ID of its own and is addressed by `directory_connector.id`.

  - `type: "connector_request_block"`

    Object type. Always `connector_request_block`.

    default: connector_request_block

  - `created_at: string`

    RFC 3339 datetime string: when the block was last set. Setting a block through this API when one is already present does not change it, and an owner who declines the connector with a block again in claude.ai moves it.

    format: date-time

  - `directory_connector: BetaDirectoryConnector`

    The blocked directory connector. When the connector directory does not show the listing to the organization, only `id` is set.

    - `type: "directory_connector"`

      Object type. Always `directory_connector`.

      default: directory_connector

    - `id: string`

      Tagged ID of the directory listing (`mcpd_` prefix). The same for every organization; distinct from the `mcpsrv_` ID an organization's enabled connector has.

    - `description: string or null`

      The listing's one-line description; null when the listing gives none, or once delisted.

    - `directory_url: string or null`

      The listing's page in the connector directory on claude.ai; null when the listing has no page yet, or once delisted.

    - `name: string or null`

      The listing's display name as members see it; when the directory no longer lists the connector, the name it last gave it, or null.

    - `url: string or null`

      The origin (scheme://host[:port]) of the server's URL, never its path or query; null when the listing has no fixed URL (none, or one chosen at enable time), or once delisted.

#### Errors

Any method can also return the general [HTTP errors](https://platform.claude.com/docs/en/api/errors?sdk=http).

Each code below is the value of `error.details.error_code` in the response body.

- `sandbox_egress_restricted` (HTTP status 403)

  The request came from a Claude sandbox with restricted network access, which is not allowed to make this request. Send it from outside the sandbox, or from a sandbox with unrestricted network access.

- `block_not_recorded` (HTTP status 503)

  The members waiting on the connector were denied, but the Connector Request Block could not be recorded. Repeat the request to finish.

#### Example

```bash
curl https://api.anthropic.com/v1/organizations/connector_request_blocks/$DIRECTORY_CONNECTOR_ID \
    -X POST \
    -H 'Content-Length: 0' \
    -H 'anthropic-version: 2026-10-21' \
    -H 'anthropic-beta: ce-connectors-2026-09-16' \
    -H "Authorization: Bearer $ANTHROPIC_API_KEY"
```

##### Response (200)

```json
{
  "created_at": "2019-12-27T18:11:19.117Z",
  "directory_connector": {
    "id": "id",
    "description": "description",
    "directory_url": "directory_url",
    "name": "name",
    "type": "directory_connector",
    "url": "url"
  },
  "type": "connector_request_block"
}
```

### Delete Connector Request Block

**DELETE** `/v1/organizations/connector_request_blocks/{directory_connector_id}`

Remove the organization's Connector Request Block for one directory connector, so that
members can ask for the connector again.

Nothing else changes: members waiting on the connector keep waiting, and the connector
is not enabled. Returns `404` when the connector is not blocked, including when its
block was already removed.

**Accepted credentials:** an Admin API key with the `write:connector_requests` scope.

Every request must include the beta header `anthropic-beta: ce-connectors-2026-09-16`. A request without it returns `404`, exactly as if the endpoint did not exist. The Connectors API is in beta and is available to Claude Enterprise organizations only. It is not available to Claude Platform (Claude Console) organizations, or to organizations with HIPAA readiness enabled.

#### Path parameters

- `directory_connector_id: string`

  ID of the connector's listing in the connector directory (prefixed `mcpd_`), the same ID as `directory_connector.id` on Connector Requests and Connector Request Blocks.

#### Headers

- `"anthropic-beta": array of AnthropicBeta`

  This endpoint is in beta: requests must send `ce-connectors-2026-09-16` in this header.

  - `string`

  - `"computer-use-2024-10-22"`

  - `"computer-use-2025-01-24"`

  - `"output-128k-2025-02-19"`

  - `"mcp-client-2025-04-04"`

  - `"mcp-client-2025-11-20"`

  - `"dev-full-thinking-2025-05-14"`

  - `"interleaved-thinking-2025-05-14"`

  - `"code-execution-2025-05-22"`

  - `"context-1m-2025-08-07"`

  - `"context-management-2025-06-27"`

  - `"model-context-window-exceeded-2025-08-26"`

  - `"fast-mode-2026-02-01"`

  - `"output-300k-2026-03-24"`

  - `"user-profiles-2026-03-24"`

  - `"user-profiles-2026-08-18"`

  - `"user-profiles-2026-09-04"`

  - `"advisor-tool-2026-03-01"`

  - `"managed-agents-2026-04-01"`

  - `"dreaming-2026-04-21"`

  - `"thinking-token-count-2026-05-13"`

  - `"server-side-fallback-2026-06-01"`

  - `"server-side-fallback-2026-07-01"`

  - `"fallback-credit-2026-06-01"`

  - `"fallback-credit-2026-07-01"`

  - `"agent-memory-2026-07-22"`

  - `"mid-conversation-tool-changes-2026-07-01"`

  - `"compact-2026-01-12"`

  - `"computer-use-2025-11-24"`

  - `"mcp-tunnels-2026-06-22"`

  - `"structured-outputs-2025-11-13"`

  - `"task-budgets-2026-03-13"`

  - `"thinking-display-updates-2026-08-18"`

  - `"mid-conversation-output-config-2026-07-01"`

  - `"thinking-binding-controls-2026-08-01"`

  - `"mid-conversation-system-clear-at-2026-08-21"`

  - `"compact-2026-09-04"`

  - `"inline-tools-2026-09-15"`

  - `"mcp-client-2026-09-15"`

  - `"ce-plugins-2026-09-01"`

  - `"spend-limit-reads-2026-09-26"`

  - `"telemetry-destinations-2026-08-11"`

  - `"webhooks-2026-10-07"`

  - `"admin-user-sign-out-2026-10-08"`

  - `"message-threads-2026-08-12"`

  - `"analytics-usage-cost-2026-08-24"`

  - `"experimental-claude-tag-2026-10-21"`

  - `"admin-ip-allowlist-2026-10-22"`

  - `"ce-claude-code-managed-settings-2026-10-06"`

  - `"ce-connectors-2026-09-16"`

  - `"ce-project-tags-2026-10-09"`

  - `"efs-2026-10-01"`

  - `"google-managed-data-controls-2026-09-01"`

  - `"mcp-client-2026-11-21"`

  - `"platform-efs-attestation-2026-11-05"`

  - `"resumption-2026-10-08"`

  - `"thinking-display-titles-2026-12-01"`

  - `"user-profiles-billing-2026-10-01"`

#### Returns

- `BetaDeletedConnectorRequestBlock object`

  - `type: "connector_request_block_deleted"`

    Object type. Always `connector_request_block_deleted`.

    default: connector_request_block_deleted

  - `directory_connector_id: string`

    The directory connector whose block was removed (prefixed `mcpd_`).

#### Errors

Any method can also return the general [HTTP errors](https://platform.claude.com/docs/en/api/errors?sdk=http).

Each code below is the value of `error.details.error_code` in the response body.

- `sandbox_egress_restricted` (HTTP status 403)

  The request came from a Claude sandbox with restricted network access, which is not allowed to make this request. Send it from outside the sandbox, or from a sandbox with unrestricted network access.

#### Example

```bash
curl https://api.anthropic.com/v1/organizations/connector_request_blocks/$DIRECTORY_CONNECTOR_ID \
    -X DELETE \
    -H 'anthropic-version: 2026-10-21' \
    -H 'anthropic-beta: ce-connectors-2026-09-16' \
    -H "Authorization: Bearer $ANTHROPIC_API_KEY"
```

##### Response (200)

```json
{
  "directory_connector_id": "directory_connector_id",
  "type": "connector_request_block_deleted"
}
```

## Organization › Telemetry Destinations

### Create a Telemetry Destination

**POST** `/v1/organizations/telemetry_destinations`

Register an OpenTelemetry destination for the organization.

The destination starts in state `enabled`. An organization can have at most 10 destinations, including disabled ones.

See the [OpenTelemetry export guide](https://platform.claude.com/docs/en/manage-claude/opentelemetry/api?sdk=http#add-a-destination) to learn more about adding a destination.

#### Headers

- `"anthropic-version": optional string`

  The version of the Claude API you want to use.

  Read more about versioning and our version history [here](https://platform.claude.com/docs/en/api/versioning?sdk=http).

- `"anthropic-beta": optional array of AnthropicBeta`

  Optional header to specify the beta version(s) you want to use.

  - `string`

  - `"computer-use-2024-10-22"`

  - `"computer-use-2025-01-24"`

  - `"output-128k-2025-02-19"`

  - `"mcp-client-2025-04-04"`

  - `"mcp-client-2025-11-20"`

  - `"dev-full-thinking-2025-05-14"`

  - `"interleaved-thinking-2025-05-14"`

  - `"code-execution-2025-05-22"`

  - `"context-1m-2025-08-07"`

  - `"context-management-2025-06-27"`

  - `"model-context-window-exceeded-2025-08-26"`

  - `"fast-mode-2026-02-01"`

  - `"output-300k-2026-03-24"`

  - `"user-profiles-2026-03-24"`

  - `"user-profiles-2026-08-18"`

  - `"user-profiles-2026-09-04"`

  - `"advisor-tool-2026-03-01"`

  - `"managed-agents-2026-04-01"`

  - `"dreaming-2026-04-21"`

  - `"thinking-token-count-2026-05-13"`

  - `"server-side-fallback-2026-06-01"`

  - `"server-side-fallback-2026-07-01"`

  - `"fallback-credit-2026-06-01"`

  - `"fallback-credit-2026-07-01"`

  - `"agent-memory-2026-07-22"`

  - `"mid-conversation-tool-changes-2026-07-01"`

  - `"compact-2026-01-12"`

  - `"computer-use-2025-11-24"`

  - `"mcp-tunnels-2026-06-22"`

  - `"structured-outputs-2025-11-13"`

  - `"task-budgets-2026-03-13"`

  - `"thinking-display-updates-2026-08-18"`

  - `"mid-conversation-output-config-2026-07-01"`

  - `"thinking-binding-controls-2026-08-01"`

  - `"mid-conversation-system-clear-at-2026-08-21"`

  - `"compact-2026-09-04"`

  - `"inline-tools-2026-09-15"`

  - `"mcp-client-2026-09-15"`

  - `"ce-plugins-2026-09-01"`

  - `"spend-limit-reads-2026-09-26"`

  - `"telemetry-destinations-2026-08-11"`

  - `"webhooks-2026-10-07"`

  - `"admin-user-sign-out-2026-10-08"`

  - `"message-threads-2026-08-12"`

  - `"analytics-usage-cost-2026-08-24"`

  - `"experimental-claude-tag-2026-10-21"`

  - `"admin-ip-allowlist-2026-10-22"`

  - `"ce-claude-code-managed-settings-2026-10-06"`

  - `"ce-connectors-2026-09-16"`

  - `"ce-project-tags-2026-10-09"`

  - `"efs-2026-10-01"`

  - `"google-managed-data-controls-2026-09-01"`

  - `"mcp-client-2026-11-21"`

  - `"platform-efs-attestation-2026-11-05"`

  - `"resumption-2026-10-08"`

  - `"thinking-display-titles-2026-12-01"`

  - `"user-profiles-billing-2026-10-01"`

#### Body parameters

- `endpoint_url: string`

  The base URL of your collector's OTLP/HTTP endpoint, for example `https://gateway.example.com`.

  The URL must use `https` and a hostname, not an IP address. The port, if given, must be 443. The URL must not contain a query string, a fragment, or a username and password. At most 2,048 characters.

  A path prefix, such as `/otlp`, is allowed. Don't include the per-signal path (`/v1/traces`), because the API appends it on delivery. If your collector takes traces on another path, also set `traces.endpoint_url`.

  minLength: 1, maxLength: 2048

- `workspaces: BetaTelemetryDestinationWorkspacesParams`

  Which of the organization's workspaces the destination covers.

  - `BetaTelemetryDestinationWorkspacesAllParams object`

    Cover every workspace of the organization. Doesn't take `workspace_ids`.

    An update that sets `all` empties the destination's workspace list.

    - `type: "all"`

  - `BetaTelemetryDestinationWorkspacesIncludeParams object`

    Cover only the workspaces on the list.

    - `type: "include"`

    - `workspace_ids: optional array of string`

      The IDs of the workspaces on the destination's list (`wrkspc_...`). At most 100 per request.

      On create, these workspaces become the destination's list. If you leave `workspace_ids` out, the list starts empty. If the API refuses one of the IDs, it doesn't create the destination.

      On update, `workspace_ids` replaces the whole list. A workspace that stays on the list keeps its entry and its `created_at`. An empty array empties the list. If you leave `workspace_ids` out and the type stays the same, the list doesn't change. If you leave it out and the type changes, the new list starts empty. After a change to `include` without `workspace_ids`, the destination doesn't cover any workspace until one is added. After a change to `exclude` without `workspace_ids`, it covers every workspace.

      An ID sent more than once is added once. An archived workspace can't be added to a list. An update can keep an archived workspace that is already on the list.

  - `BetaTelemetryDestinationWorkspacesExcludeParams object`

    Cover every workspace of the organization except the workspaces on the list.

    - `type: "exclude"`

    - `workspace_ids: optional array of string`

      The IDs of the workspaces on the destination's list (`wrkspc_...`). At most 100 per request.

      On create, these workspaces become the destination's list. If you leave `workspace_ids` out, the list starts empty. If the API refuses one of the IDs, it doesn't create the destination.

      On update, `workspace_ids` replaces the whole list. A workspace that stays on the list keeps its entry and its `created_at`. An empty array empties the list. If you leave `workspace_ids` out and the type stays the same, the list doesn't change. If you leave it out and the type changes, the new list starts empty. After a change to `include` without `workspace_ids`, the destination doesn't cover any workspace until one is added. After a change to `exclude` without `workspace_ids`, it covers every workspace.

      An ID sent more than once is added once. An archived workspace can't be added to a list. An update can keep an archived workspace that is already on the list.

- `display_name: optional string or null`

  Human-readable name for the destination. Optional. 1 to 255 characters.

- `headers: optional map[string]`

  Request headers that the API sends with every delivery, typically your collector's authentication header (for example `authorization`).

  The API never returns the values. Reads show only `header_names`.

  At most 20 headers. Names are at most 128 characters. Two names can't differ only in case. Values are printable ASCII, at most 4,096 characters, and can't begin or end with a space. Names and values together are at most 16,384 bytes.

  Reserved names are rejected, for example `host`, `cookie`, `user-agent`, and names that start with `content-`, `proxy-`, `x-forwarded-`, or `anthropic-`. For this check, `_` in a name counts as `-`.

- `traces: optional BetaTelemetryDestinationTracesParams or null`

  The settings for the traces that the destination receives. If you leave it out, every setting takes its default.

  - `content_mode: optional BetaTelemetryDestinationContentMode or null`

    What the exported spans contain. Defaults to `metadata_only` on create.

    On update, `null` sets `metadata_only`.

    - `"metadata_only"`

      The spans contain identifiers, timing, status, token counts, and similar metadata. They don't contain prompt text, completion text, or tool inputs and outputs.

    - `"content"`

      The spans contain the same metadata as `metadata_only`, plus message and tool content.

      An organization with a data-handling restriction, such as under HIPAA, can't choose this mode. The API exports only metadata for such an organization, even to a destination that already has `content`.

  - `enabled: optional boolean`

    Whether the destination receives traces. Defaults to true on create. It cannot be null.

  - `endpoint_url: optional string or null`

    The full URL of your collector's traces endpoint, for a collector that takes traces on a path other than `/v1/traces`. The API posts traces to it exactly as given and appends nothing.

    The same rules as for the destination's `endpoint_url` apply, except that any path is allowed. It must have the same scheme, host, and port as the destination's `endpoint_url`. At most 2,048 characters.

    On create, `null` is the same as leaving it out. On update, `null` removes it. The API then posts traces to the destination's `endpoint_url` with `/v1/traces` appended. A change of this URL alone keeps the registered headers.

    maxLength: 2048

  - `max_content_bytes: optional number or null`

    The most bytes of content that one exported span can contain, from 1 up to the API's maximum. `null` sets no bound, so only the API's maximum applies.

    On create, leaving it out is the same as `null`. The error for a value above the maximum states the maximum.

    format: int32

#### Returns

- `BetaTelemetryDestination object`

  An OpenTelemetry destination: an OTLP/HTTP endpoint, the request headers sent with every delivery to it, what the exported spans contain, and which workspaces it covers. A destination belongs to an organization. A workspace's spans go to every enabled destination that covers it.

  - `type: "telemetry_destination"`

  - `id: string`

    The unique ID of the destination (`tdst_...`).

  - `created_at: string`

    Time the destination was created.

    format: date-time

  - `delivery_health: BetaTelemetryDestinationDeliveryHealth`

    The most recent delivery results for this destination.

    - `traces: BetaTelemetryDestinationSignalDeliveryHealth`

      The most recent results of the deliveries of spans to this destination.

      - `last_error: string or null`

        A message that describes the most recent failed delivery to the destination, or `null` if no delivery has failed yet.

        Examples are `temporary DNS failure`, `TLS failure`, `timeout`, `connection failure`, `invalid address`, `HTTP error (status 503)`, and `redirect (status 301)`. The message is `invalid address` both for a hostname that doesn't exist and for an address that isn't publicly routable. It never contains the endpoint's response body, a header value, a network address, or TLS details.

        `last_error` and `last_error_at` always change together. A later successful delivery doesn't clear them. If `last_success_at` is later than `last_error_at`, a delivery has succeeded since this failure.

        See the [OpenTelemetry export guide](https://platform.claude.com/docs/en/manage-claude/opentelemetry/api?sdk=http#delivery-errors) to learn the likely cause of each error.

      - `last_error_at: string or null`

        Time of the failure that `last_error` describes. Changes together with `last_error`. Null until a delivery first fails.

        format: date-time

      - `last_success_at: string or null`

        Time of the most recent successful delivery to the destination, or `null` if no delivery has succeeded yet.

        format: date-time

  - `display_name: string or null`

    Human-readable name for the destination. Null when none was set.

  - `endpoint_url: string`

    The base URL of the destination's OTLP/HTTP endpoint, exactly as registered.

    The API appends the per-signal path, such as `/v1/traces`, on delivery, unless `traces.endpoint_url` is set.

  - `header_names: array of string`

    Names of the registered request headers. Header values are write-only and are never returned.

  - `state: BetaTelemetryDestinationState`

    Whether the destination receives deliveries.

    - `BetaTelemetryDestinationStateEnabled object`

      The telemetry destination receives the spans of the workspaces that it covers.

      - `type: "enabled"`

    - `BetaTelemetryDestinationStateDisabled object`

      The API doesn't deliver anything to the telemetry destination.

      Spans produced while it is disabled aren't delivered later.

      - `type: "disabled"`

      - `reason: BetaTelemetryDestinationDisabledReason`

        Whether a caller or the API disabled the destination and, when the API did, why. Read-only.

        - `BetaTelemetryDestinationDisabledReasonCaller object`

          A caller disabled the destination with an update that set `state` to `disabled`.

          - `type: "caller"`

        - `BetaTelemetryDestinationDisabledReasonSustainedFailure object`

          The API disabled the destination because deliveries to it failed, with no successful delivery in between, for longer than a threshold that Anthropic configures and that is not part of this contract. The reason is `invalid_address` instead when the most recent failed delivery failed with an invalid address.

          - `type: "sustained_failure"`

        - `BetaTelemetryDestinationDisabledReasonInvalidAddress object`

          The API disabled the destination because deliveries to it failed for longer than the same threshold as for `sustained_failure`, and the most recent failed delivery failed with an invalid address: the DNS answer says that the endpoint's hostname doesn't exist or doesn't have an address, or the address that the API would connect to isn't publicly routable or is reserved, for example a loopback, link-local, private-network, or cloud-metadata address. The API doesn't connect to such an address, and retries the delivery a bounded number of times as it does after a timeout. A timeout or a server failure of the DNS lookup is a temporary DNS failure instead, not an invalid address.

          - `type: "invalid_address"`

        - `BetaTelemetryDestinationDisabledReasonRedirect object`

          The API disabled the destination because the endpoint answered a delivery with a 3xx status. Redirects are never followed, and one such answer disables the destination at once.

          - `type: "redirect"`

  - `traces: BetaTelemetryDestinationTraces`

    The destination's settings for the traces it receives.

    - `content_mode: BetaTelemetryDestinationContentMode`

      What the exported spans contain.

      - `"metadata_only"`

        The spans contain identifiers, timing, status, token counts, and similar metadata. They don't contain prompt text, completion text, or tool inputs and outputs.

      - `"content"`

        The spans contain the same metadata as `metadata_only`, plus message and tool content.

        An organization with a data-handling restriction, such as under HIPAA, can't choose this mode. The API exports only metadata for such an organization, even to a destination that already has `content`.

    - `enabled: boolean`

      Whether the destination receives traces. A destination whose `enabled` is false keeps its other settings.

    - `endpoint_url: string or null`

      The full URL that the API posts traces to, exactly as registered, or `null` if the destination doesn't have one.

      When it is `null`, the API posts traces to the destination's `endpoint_url` with `/v1/traces` appended.

    - `max_content_bytes: number or null`

      The most bytes of content that one exported span can contain, or `null` if only the API's maximum applies.

      Content means model prompts and responses, and tool inputs and outputs. The API shortens longer content to this size before it delivers the span. A destination whose `content_mode` is `metadata_only` keeps this value. It applies once `content_mode` is `content`.

      format: int32

  - `updated_at: string`

    Time of the last change to the destination's configuration or state. Changes to `delivery_health` don't change it.

    An update that sets a header value always changes it, even when the value is the same as before. Adding or removing a single workspace on the destination's list doesn't change it. An update that changes the list does.

    format: date-time

  - `workspaces: BetaTelemetryDestinationWorkspaces`

    Which of the organization's workspaces the destination covers.

    - `BetaTelemetryDestinationWorkspacesAll object`

      The destination covers every workspace of the organization, including the default workspace, archived workspaces, and workspaces created later. It doesn't have a list.

      - `type: "all"`

    - `BetaTelemetryDestinationWorkspacesInclude object`

      The destination covers the workspaces on its list, and no others.

      - `type: "include"`

    - `BetaTelemetryDestinationWorkspacesExclude object`

      The destination covers every workspace of the organization except the workspaces on its list. A workspace created later is covered until it is added to the list.

      - `type: "exclude"`

#### Example

```bash
curl https://api.anthropic.com/v1/organizations/telemetry_destinations \
    -H 'Content-Type: application/json' \
    -H 'anthropic-version: 2026-10-21' \
    -H "Authorization: Bearer $ANTHROPIC_API_KEY" \
    -d '{
          "endpoint_url": "https://gateway.example.com",
          "workspaces": {
            "type": "all"
          }
        }'
```

##### Response (200)

```json
{
  "id": "id",
  "created_at": "2019-12-27T18:11:19.117Z",
  "delivery_health": {
    "traces": {
      "last_error": "last_error",
      "last_error_at": "2019-12-27T18:11:19.117Z",
      "last_success_at": "2019-12-27T18:11:19.117Z"
    }
  },
  "display_name": "display_name",
  "endpoint_url": "endpoint_url",
  "header_names": [
    "string"
  ],
  "state": {
    "type": "enabled"
  },
  "traces": {
    "content_mode": "metadata_only",
    "enabled": true,
    "endpoint_url": "endpoint_url",
    "max_content_bytes": 0
  },
  "type": "telemetry_destination",
  "updated_at": "2019-12-27T18:11:19.117Z",
  "workspaces": {
    "type": "all"
  }
}
```

#### Example (Claude Platform on AWS)

```bash
curl https://aws-external-anthropic.$AWS_REGION.api.aws/v1/organizations/telemetry_destinations \
    -H 'Content-Type: application/json' \
    -H 'anthropic-version: 2026-10-21' \
    --aws-sigv4 "aws:amz:$AWS_REGION:aws-external-anthropic" \
    --user "$AWS_ACCESS_KEY_ID:$AWS_SECRET_ACCESS_KEY" \
    -H "x-amz-security-token: $AWS_SESSION_TOKEN" \
    -H "anthropic-workspace-id: $ANTHROPIC_AWS_WORKSPACE_ID" \
    -d '{
          "endpoint_url": "https://gateway.example.com",
          "workspaces": {
            "type": "all"
          }
        }'
```

#### Example (Google Cloud, Anthropic managed)

```bash
curl https://claude.googleapis.com/v1/projects/$ANTHROPIC_GOOGLE_CLOUD_PROJECT/locations/global/claudeOrganization/invoke/v1/organizations/telemetry_destinations \
    -H 'Content-Type: application/json' \
    -H 'anthropic-version: 2026-10-21' \
    -H "Authorization: Bearer $(gcloud auth application-default print-access-token)" \
    -d '{
          "endpoint_url": "https://gateway.example.com",
          "workspaces": {
            "type": "all"
          }
        }'
```

### List Telemetry Destinations

**GET** `/v1/organizations/telemetry_destinations`

List the organization's destinations, newest first, optionally only those that cover given workspaces.

See the [OpenTelemetry export guide](https://platform.claude.com/docs/en/manage-claude/opentelemetry/api?sdk=http) to learn more about destinations.

#### Query parameters

- `limit: optional number`

  Number of destinations to return per page, between 1 and 1,000. Defaults to 20.

  format: int32

- `page: optional string`

  Opaque cursor from a previous response's `next_page`. Leave it out to get the first page.

- `"workspace_ids[]": optional array of string`

  Return only the destinations that cover at least one of these workspaces (`wrkspc_...`).

  Send at most 100 IDs, as `workspace_ids[]`. A destination covers a workspace when its `workspaces.type` is `all`, when its `include` list has the workspace, or when its `exclude` list doesn't have it. Destinations in either state can match. An ID that isn't the ID of one of the organization's workspaces doesn't match any destination, not even one whose type is `all`.

#### Headers

- `"anthropic-version": optional string`

  The version of the Claude API you want to use.

  Read more about versioning and our version history [here](https://platform.claude.com/docs/en/api/versioning?sdk=http).

- `"anthropic-beta": optional array of AnthropicBeta`

  Optional header to specify the beta version(s) you want to use.

  - `string`

  - `"computer-use-2024-10-22"`

  - `"computer-use-2025-01-24"`

  - `"output-128k-2025-02-19"`

  - `"mcp-client-2025-04-04"`

  - `"mcp-client-2025-11-20"`

  - `"dev-full-thinking-2025-05-14"`

  - `"interleaved-thinking-2025-05-14"`

  - `"code-execution-2025-05-22"`

  - `"context-1m-2025-08-07"`

  - `"context-management-2025-06-27"`

  - `"model-context-window-exceeded-2025-08-26"`

  - `"fast-mode-2026-02-01"`

  - `"output-300k-2026-03-24"`

  - `"user-profiles-2026-03-24"`

  - `"user-profiles-2026-08-18"`

  - `"user-profiles-2026-09-04"`

  - `"advisor-tool-2026-03-01"`

  - `"managed-agents-2026-04-01"`

  - `"dreaming-2026-04-21"`

  - `"thinking-token-count-2026-05-13"`

  - `"server-side-fallback-2026-06-01"`

  - `"server-side-fallback-2026-07-01"`

  - `"fallback-credit-2026-06-01"`

  - `"fallback-credit-2026-07-01"`

  - `"agent-memory-2026-07-22"`

  - `"mid-conversation-tool-changes-2026-07-01"`

  - `"compact-2026-01-12"`

  - `"computer-use-2025-11-24"`

  - `"mcp-tunnels-2026-06-22"`

  - `"structured-outputs-2025-11-13"`

  - `"task-budgets-2026-03-13"`

  - `"thinking-display-updates-2026-08-18"`

  - `"mid-conversation-output-config-2026-07-01"`

  - `"thinking-binding-controls-2026-08-01"`

  - `"mid-conversation-system-clear-at-2026-08-21"`

  - `"compact-2026-09-04"`

  - `"inline-tools-2026-09-15"`

  - `"mcp-client-2026-09-15"`

  - `"ce-plugins-2026-09-01"`

  - `"spend-limit-reads-2026-09-26"`

  - `"telemetry-destinations-2026-08-11"`

  - `"webhooks-2026-10-07"`

  - `"admin-user-sign-out-2026-10-08"`

  - `"message-threads-2026-08-12"`

  - `"analytics-usage-cost-2026-08-24"`

  - `"experimental-claude-tag-2026-10-21"`

  - `"admin-ip-allowlist-2026-10-22"`

  - `"ce-claude-code-managed-settings-2026-10-06"`

  - `"ce-connectors-2026-09-16"`

  - `"ce-project-tags-2026-10-09"`

  - `"efs-2026-10-01"`

  - `"google-managed-data-controls-2026-09-01"`

  - `"mcp-client-2026-11-21"`

  - `"platform-efs-attestation-2026-11-05"`

  - `"resumption-2026-10-08"`

  - `"thinking-display-titles-2026-12-01"`

  - `"user-profiles-billing-2026-10-01"`

#### Returns

- `data: array of BetaTelemetryDestination`

  Destinations on this page, newest first.

  - `type: "telemetry_destination"`

  - `id: string`

    The unique ID of the destination (`tdst_...`).

  - `created_at: string`

    Time the destination was created.

    format: date-time

  - `delivery_health: BetaTelemetryDestinationDeliveryHealth`

    The most recent delivery results for this destination.

    - `traces: BetaTelemetryDestinationSignalDeliveryHealth`

      The most recent results of the deliveries of spans to this destination.

      - `last_error: string or null`

        A message that describes the most recent failed delivery to the destination, or `null` if no delivery has failed yet.

        Examples are `temporary DNS failure`, `TLS failure`, `timeout`, `connection failure`, `invalid address`, `HTTP error (status 503)`, and `redirect (status 301)`. The message is `invalid address` both for a hostname that doesn't exist and for an address that isn't publicly routable. It never contains the endpoint's response body, a header value, a network address, or TLS details.

        `last_error` and `last_error_at` always change together. A later successful delivery doesn't clear them. If `last_success_at` is later than `last_error_at`, a delivery has succeeded since this failure.

        See the [OpenTelemetry export guide](https://platform.claude.com/docs/en/manage-claude/opentelemetry/api?sdk=http#delivery-errors) to learn the likely cause of each error.

      - `last_error_at: string or null`

        Time of the failure that `last_error` describes. Changes together with `last_error`. Null until a delivery first fails.

        format: date-time

      - `last_success_at: string or null`

        Time of the most recent successful delivery to the destination, or `null` if no delivery has succeeded yet.

        format: date-time

  - `display_name: string or null`

    Human-readable name for the destination. Null when none was set.

  - `endpoint_url: string`

    The base URL of the destination's OTLP/HTTP endpoint, exactly as registered.

    The API appends the per-signal path, such as `/v1/traces`, on delivery, unless `traces.endpoint_url` is set.

  - `header_names: array of string`

    Names of the registered request headers. Header values are write-only and are never returned.

  - `state: BetaTelemetryDestinationState`

    Whether the destination receives deliveries.

    - `BetaTelemetryDestinationStateEnabled object`

      The telemetry destination receives the spans of the workspaces that it covers.

      - `type: "enabled"`

    - `BetaTelemetryDestinationStateDisabled object`

      The API doesn't deliver anything to the telemetry destination.

      Spans produced while it is disabled aren't delivered later.

      - `type: "disabled"`

      - `reason: BetaTelemetryDestinationDisabledReason`

        Whether a caller or the API disabled the destination and, when the API did, why. Read-only.

        - `BetaTelemetryDestinationDisabledReasonCaller object`

          A caller disabled the destination with an update that set `state` to `disabled`.

          - `type: "caller"`

        - `BetaTelemetryDestinationDisabledReasonSustainedFailure object`

          The API disabled the destination because deliveries to it failed, with no successful delivery in between, for longer than a threshold that Anthropic configures and that is not part of this contract. The reason is `invalid_address` instead when the most recent failed delivery failed with an invalid address.

          - `type: "sustained_failure"`

        - `BetaTelemetryDestinationDisabledReasonInvalidAddress object`

          The API disabled the destination because deliveries to it failed for longer than the same threshold as for `sustained_failure`, and the most recent failed delivery failed with an invalid address: the DNS answer says that the endpoint's hostname doesn't exist or doesn't have an address, or the address that the API would connect to isn't publicly routable or is reserved, for example a loopback, link-local, private-network, or cloud-metadata address. The API doesn't connect to such an address, and retries the delivery a bounded number of times as it does after a timeout. A timeout or a server failure of the DNS lookup is a temporary DNS failure instead, not an invalid address.

          - `type: "invalid_address"`

        - `BetaTelemetryDestinationDisabledReasonRedirect object`

          The API disabled the destination because the endpoint answered a delivery with a 3xx status. Redirects are never followed, and one such answer disables the destination at once.

          - `type: "redirect"`

  - `traces: BetaTelemetryDestinationTraces`

    The destination's settings for the traces it receives.

    - `content_mode: BetaTelemetryDestinationContentMode`

      What the exported spans contain.

      - `"metadata_only"`

        The spans contain identifiers, timing, status, token counts, and similar metadata. They don't contain prompt text, completion text, or tool inputs and outputs.

      - `"content"`

        The spans contain the same metadata as `metadata_only`, plus message and tool content.

        An organization with a data-handling restriction, such as under HIPAA, can't choose this mode. The API exports only metadata for such an organization, even to a destination that already has `content`.

    - `enabled: boolean`

      Whether the destination receives traces. A destination whose `enabled` is false keeps its other settings.

    - `endpoint_url: string or null`

      The full URL that the API posts traces to, exactly as registered, or `null` if the destination doesn't have one.

      When it is `null`, the API posts traces to the destination's `endpoint_url` with `/v1/traces` appended.

    - `max_content_bytes: number or null`

      The most bytes of content that one exported span can contain, or `null` if only the API's maximum applies.

      Content means model prompts and responses, and tool inputs and outputs. The API shortens longer content to this size before it delivers the span. A destination whose `content_mode` is `metadata_only` keeps this value. It applies once `content_mode` is `content`.

      format: int32

  - `updated_at: string`

    Time of the last change to the destination's configuration or state. Changes to `delivery_health` don't change it.

    An update that sets a header value always changes it, even when the value is the same as before. Adding or removing a single workspace on the destination's list doesn't change it. An update that changes the list does.

    format: date-time

  - `workspaces: BetaTelemetryDestinationWorkspaces`

    Which of the organization's workspaces the destination covers.

    - `BetaTelemetryDestinationWorkspacesAll object`

      The destination covers every workspace of the organization, including the default workspace, archived workspaces, and workspaces created later. It doesn't have a list.

      - `type: "all"`

    - `BetaTelemetryDestinationWorkspacesInclude object`

      The destination covers the workspaces on its list, and no others.

      - `type: "include"`

    - `BetaTelemetryDestinationWorkspacesExclude object`

      The destination covers every workspace of the organization except the workspaces on its list. A workspace created later is covered until it is added to the list.

      - `type: "exclude"`

- `next_page: string or null`

  Cursor for the next page. Null on the last page.

#### Example

```bash
curl https://api.anthropic.com/v1/organizations/telemetry_destinations \
    -H 'anthropic-version: 2026-10-21' \
    -H "Authorization: Bearer $ANTHROPIC_API_KEY"
```

##### Response (200)

```json
{
  "data": [
    {
      "id": "id",
      "created_at": "2019-12-27T18:11:19.117Z",
      "delivery_health": {
        "traces": {
          "last_error": "last_error",
          "last_error_at": "2019-12-27T18:11:19.117Z",
          "last_success_at": "2019-12-27T18:11:19.117Z"
        }
      },
      "display_name": "display_name",
      "endpoint_url": "endpoint_url",
      "header_names": [
        "string"
      ],
      "state": {
        "type": "enabled"
      },
      "traces": {
        "content_mode": "metadata_only",
        "enabled": true,
        "endpoint_url": "endpoint_url",
        "max_content_bytes": 0
      },
      "type": "telemetry_destination",
      "updated_at": "2019-12-27T18:11:19.117Z",
      "workspaces": {
        "type": "all"
      }
    }
  ],
  "next_page": "next_page"
}
```

#### Example (Claude Platform on AWS)

```bash
curl https://aws-external-anthropic.$AWS_REGION.api.aws/v1/organizations/telemetry_destinations \
    -H 'anthropic-version: 2026-10-21' \
    --aws-sigv4 "aws:amz:$AWS_REGION:aws-external-anthropic" \
    --user "$AWS_ACCESS_KEY_ID:$AWS_SECRET_ACCESS_KEY" \
    -H "x-amz-security-token: $AWS_SESSION_TOKEN" \
    -H "anthropic-workspace-id: $ANTHROPIC_AWS_WORKSPACE_ID"
```

#### Example (Google Cloud, Anthropic managed)

```bash
curl https://claude.googleapis.com/v1/projects/$ANTHROPIC_GOOGLE_CLOUD_PROJECT/locations/global/claudeOrganization/invoke/v1/organizations/telemetry_destinations \
    -H 'anthropic-version: 2026-10-21' \
    -H "Authorization: Bearer $(gcloud auth application-default print-access-token)"
```

### Retrieve a Telemetry Destination

**GET** `/v1/organizations/telemetry_destinations/{destination_id}`

Read a destination's configuration, state, and most recent delivery results.

See the [OpenTelemetry export guide](https://platform.claude.com/docs/en/manage-claude/opentelemetry/api?sdk=http#delivery-and-health) to learn how the API delivers spans and when it disables a destination.

#### Path parameters

- `destination_id: string`

  ID of the destination (`tdst_...`).

#### Headers

- `"anthropic-version": optional string`

  The version of the Claude API you want to use.

  Read more about versioning and our version history [here](https://platform.claude.com/docs/en/api/versioning?sdk=http).

- `"anthropic-beta": optional array of AnthropicBeta`

  Optional header to specify the beta version(s) you want to use.

  - `string`

  - `"computer-use-2024-10-22"`

  - `"computer-use-2025-01-24"`

  - `"output-128k-2025-02-19"`

  - `"mcp-client-2025-04-04"`

  - `"mcp-client-2025-11-20"`

  - `"dev-full-thinking-2025-05-14"`

  - `"interleaved-thinking-2025-05-14"`

  - `"code-execution-2025-05-22"`

  - `"context-1m-2025-08-07"`

  - `"context-management-2025-06-27"`

  - `"model-context-window-exceeded-2025-08-26"`

  - `"fast-mode-2026-02-01"`

  - `"output-300k-2026-03-24"`

  - `"user-profiles-2026-03-24"`

  - `"user-profiles-2026-08-18"`

  - `"user-profiles-2026-09-04"`

  - `"advisor-tool-2026-03-01"`

  - `"managed-agents-2026-04-01"`

  - `"dreaming-2026-04-21"`

  - `"thinking-token-count-2026-05-13"`

  - `"server-side-fallback-2026-06-01"`

  - `"server-side-fallback-2026-07-01"`

  - `"fallback-credit-2026-06-01"`

  - `"fallback-credit-2026-07-01"`

  - `"agent-memory-2026-07-22"`

  - `"mid-conversation-tool-changes-2026-07-01"`

  - `"compact-2026-01-12"`

  - `"computer-use-2025-11-24"`

  - `"mcp-tunnels-2026-06-22"`

  - `"structured-outputs-2025-11-13"`

  - `"task-budgets-2026-03-13"`

  - `"thinking-display-updates-2026-08-18"`

  - `"mid-conversation-output-config-2026-07-01"`

  - `"thinking-binding-controls-2026-08-01"`

  - `"mid-conversation-system-clear-at-2026-08-21"`

  - `"compact-2026-09-04"`

  - `"inline-tools-2026-09-15"`

  - `"mcp-client-2026-09-15"`

  - `"ce-plugins-2026-09-01"`

  - `"spend-limit-reads-2026-09-26"`

  - `"telemetry-destinations-2026-08-11"`

  - `"webhooks-2026-10-07"`

  - `"admin-user-sign-out-2026-10-08"`

  - `"message-threads-2026-08-12"`

  - `"analytics-usage-cost-2026-08-24"`

  - `"experimental-claude-tag-2026-10-21"`

  - `"admin-ip-allowlist-2026-10-22"`

  - `"ce-claude-code-managed-settings-2026-10-06"`

  - `"ce-connectors-2026-09-16"`

  - `"ce-project-tags-2026-10-09"`

  - `"efs-2026-10-01"`

  - `"google-managed-data-controls-2026-09-01"`

  - `"mcp-client-2026-11-21"`

  - `"platform-efs-attestation-2026-11-05"`

  - `"resumption-2026-10-08"`

  - `"thinking-display-titles-2026-12-01"`

  - `"user-profiles-billing-2026-10-01"`

#### Returns

- `BetaTelemetryDestination object`

  An OpenTelemetry destination: an OTLP/HTTP endpoint, the request headers sent with every delivery to it, what the exported spans contain, and which workspaces it covers. A destination belongs to an organization. A workspace's spans go to every enabled destination that covers it.

  - `type: "telemetry_destination"`

  - `id: string`

    The unique ID of the destination (`tdst_...`).

  - `created_at: string`

    Time the destination was created.

    format: date-time

  - `delivery_health: BetaTelemetryDestinationDeliveryHealth`

    The most recent delivery results for this destination.

    - `traces: BetaTelemetryDestinationSignalDeliveryHealth`

      The most recent results of the deliveries of spans to this destination.

      - `last_error: string or null`

        A message that describes the most recent failed delivery to the destination, or `null` if no delivery has failed yet.

        Examples are `temporary DNS failure`, `TLS failure`, `timeout`, `connection failure`, `invalid address`, `HTTP error (status 503)`, and `redirect (status 301)`. The message is `invalid address` both for a hostname that doesn't exist and for an address that isn't publicly routable. It never contains the endpoint's response body, a header value, a network address, or TLS details.

        `last_error` and `last_error_at` always change together. A later successful delivery doesn't clear them. If `last_success_at` is later than `last_error_at`, a delivery has succeeded since this failure.

        See the [OpenTelemetry export guide](https://platform.claude.com/docs/en/manage-claude/opentelemetry/api?sdk=http#delivery-errors) to learn the likely cause of each error.

      - `last_error_at: string or null`

        Time of the failure that `last_error` describes. Changes together with `last_error`. Null until a delivery first fails.

        format: date-time

      - `last_success_at: string or null`

        Time of the most recent successful delivery to the destination, or `null` if no delivery has succeeded yet.

        format: date-time

  - `display_name: string or null`

    Human-readable name for the destination. Null when none was set.

  - `endpoint_url: string`

    The base URL of the destination's OTLP/HTTP endpoint, exactly as registered.

    The API appends the per-signal path, such as `/v1/traces`, on delivery, unless `traces.endpoint_url` is set.

  - `header_names: array of string`

    Names of the registered request headers. Header values are write-only and are never returned.

  - `state: BetaTelemetryDestinationState`

    Whether the destination receives deliveries.

    - `BetaTelemetryDestinationStateEnabled object`

      The telemetry destination receives the spans of the workspaces that it covers.

      - `type: "enabled"`

    - `BetaTelemetryDestinationStateDisabled object`

      The API doesn't deliver anything to the telemetry destination.

      Spans produced while it is disabled aren't delivered later.

      - `type: "disabled"`

      - `reason: BetaTelemetryDestinationDisabledReason`

        Whether a caller or the API disabled the destination and, when the API did, why. Read-only.

        - `BetaTelemetryDestinationDisabledReasonCaller object`

          A caller disabled the destination with an update that set `state` to `disabled`.

          - `type: "caller"`

        - `BetaTelemetryDestinationDisabledReasonSustainedFailure object`

          The API disabled the destination because deliveries to it failed, with no successful delivery in between, for longer than a threshold that Anthropic configures and that is not part of this contract. The reason is `invalid_address` instead when the most recent failed delivery failed with an invalid address.

          - `type: "sustained_failure"`

        - `BetaTelemetryDestinationDisabledReasonInvalidAddress object`

          The API disabled the destination because deliveries to it failed for longer than the same threshold as for `sustained_failure`, and the most recent failed delivery failed with an invalid address: the DNS answer says that the endpoint's hostname doesn't exist or doesn't have an address, or the address that the API would connect to isn't publicly routable or is reserved, for example a loopback, link-local, private-network, or cloud-metadata address. The API doesn't connect to such an address, and retries the delivery a bounded number of times as it does after a timeout. A timeout or a server failure of the DNS lookup is a temporary DNS failure instead, not an invalid address.

          - `type: "invalid_address"`

        - `BetaTelemetryDestinationDisabledReasonRedirect object`

          The API disabled the destination because the endpoint answered a delivery with a 3xx status. Redirects are never followed, and one such answer disables the destination at once.

          - `type: "redirect"`

  - `traces: BetaTelemetryDestinationTraces`

    The destination's settings for the traces it receives.

    - `content_mode: BetaTelemetryDestinationContentMode`

      What the exported spans contain.

      - `"metadata_only"`

        The spans contain identifiers, timing, status, token counts, and similar metadata. They don't contain prompt text, completion text, or tool inputs and outputs.

      - `"content"`

        The spans contain the same metadata as `metadata_only`, plus message and tool content.

        An organization with a data-handling restriction, such as under HIPAA, can't choose this mode. The API exports only metadata for such an organization, even to a destination that already has `content`.

    - `enabled: boolean`

      Whether the destination receives traces. A destination whose `enabled` is false keeps its other settings.

    - `endpoint_url: string or null`

      The full URL that the API posts traces to, exactly as registered, or `null` if the destination doesn't have one.

      When it is `null`, the API posts traces to the destination's `endpoint_url` with `/v1/traces` appended.

    - `max_content_bytes: number or null`

      The most bytes of content that one exported span can contain, or `null` if only the API's maximum applies.

      Content means model prompts and responses, and tool inputs and outputs. The API shortens longer content to this size before it delivers the span. A destination whose `content_mode` is `metadata_only` keeps this value. It applies once `content_mode` is `content`.

      format: int32

  - `updated_at: string`

    Time of the last change to the destination's configuration or state. Changes to `delivery_health` don't change it.

    An update that sets a header value always changes it, even when the value is the same as before. Adding or removing a single workspace on the destination's list doesn't change it. An update that changes the list does.

    format: date-time

  - `workspaces: BetaTelemetryDestinationWorkspaces`

    Which of the organization's workspaces the destination covers.

    - `BetaTelemetryDestinationWorkspacesAll object`

      The destination covers every workspace of the organization, including the default workspace, archived workspaces, and workspaces created later. It doesn't have a list.

      - `type: "all"`

    - `BetaTelemetryDestinationWorkspacesInclude object`

      The destination covers the workspaces on its list, and no others.

      - `type: "include"`

    - `BetaTelemetryDestinationWorkspacesExclude object`

      The destination covers every workspace of the organization except the workspaces on its list. A workspace created later is covered until it is added to the list.

      - `type: "exclude"`

#### Example

```bash
curl https://api.anthropic.com/v1/organizations/telemetry_destinations/$DESTINATION_ID \
    -H 'anthropic-version: 2026-10-21' \
    -H "Authorization: Bearer $ANTHROPIC_API_KEY"
```

##### Response (200)

```json
{
  "id": "id",
  "created_at": "2019-12-27T18:11:19.117Z",
  "delivery_health": {
    "traces": {
      "last_error": "last_error",
      "last_error_at": "2019-12-27T18:11:19.117Z",
      "last_success_at": "2019-12-27T18:11:19.117Z"
    }
  },
  "display_name": "display_name",
  "endpoint_url": "endpoint_url",
  "header_names": [
    "string"
  ],
  "state": {
    "type": "enabled"
  },
  "traces": {
    "content_mode": "metadata_only",
    "enabled": true,
    "endpoint_url": "endpoint_url",
    "max_content_bytes": 0
  },
  "type": "telemetry_destination",
  "updated_at": "2019-12-27T18:11:19.117Z",
  "workspaces": {
    "type": "all"
  }
}
```

#### Example (Claude Platform on AWS)

```bash
curl https://aws-external-anthropic.$AWS_REGION.api.aws/v1/organizations/telemetry_destinations/$DESTINATION_ID \
    -H 'anthropic-version: 2026-10-21' \
    --aws-sigv4 "aws:amz:$AWS_REGION:aws-external-anthropic" \
    --user "$AWS_ACCESS_KEY_ID:$AWS_SECRET_ACCESS_KEY" \
    -H "x-amz-security-token: $AWS_SESSION_TOKEN" \
    -H "anthropic-workspace-id: $ANTHROPIC_AWS_WORKSPACE_ID"
```

#### Example (Google Cloud, Anthropic managed)

```bash
curl https://claude.googleapis.com/v1/projects/$ANTHROPIC_GOOGLE_CLOUD_PROJECT/locations/global/claudeOrganization/invoke/v1/organizations/telemetry_destinations/$DESTINATION_ID \
    -H 'anthropic-version: 2026-10-21' \
    -H "Authorization: Bearer $(gcloud auth application-default print-access-token)"
```

### Update a Telemetry Destination

**POST** `/v1/organizations/telemetry_destinations/{destination_id}`

Change a telemetry destination's settings, its state, or which workspaces it covers.

Send at least one field. Omitted fields keep their stored values, except the registered headers, which a change of the endpoint's hostname or port removes. Only `display_name`, `traces`, `traces.endpoint_url`, `traces.content_mode`, `traces.max_content_bytes`, and individual `headers` values accept `null`.

If another request changes the destination while the update runs, the API returns a 409 `conflict_error`. Read the destination again, then retry the update.

See the [OpenTelemetry export guide](https://platform.claude.com/docs/en/manage-claude/opentelemetry/api?sdk=http#delivery-and-health) to learn more about changing a destination.

#### Path parameters

- `destination_id: string`

  ID of the destination (`tdst_...`).

#### Headers

- `"anthropic-version": optional string`

  The version of the Claude API you want to use.

  Read more about versioning and our version history [here](https://platform.claude.com/docs/en/api/versioning?sdk=http).

- `"anthropic-beta": optional array of AnthropicBeta`

  Optional header to specify the beta version(s) you want to use.

  - `string`

  - `"computer-use-2024-10-22"`

  - `"computer-use-2025-01-24"`

  - `"output-128k-2025-02-19"`

  - `"mcp-client-2025-04-04"`

  - `"mcp-client-2025-11-20"`

  - `"dev-full-thinking-2025-05-14"`

  - `"interleaved-thinking-2025-05-14"`

  - `"code-execution-2025-05-22"`

  - `"context-1m-2025-08-07"`

  - `"context-management-2025-06-27"`

  - `"model-context-window-exceeded-2025-08-26"`

  - `"fast-mode-2026-02-01"`

  - `"output-300k-2026-03-24"`

  - `"user-profiles-2026-03-24"`

  - `"user-profiles-2026-08-18"`

  - `"user-profiles-2026-09-04"`

  - `"advisor-tool-2026-03-01"`

  - `"managed-agents-2026-04-01"`

  - `"dreaming-2026-04-21"`

  - `"thinking-token-count-2026-05-13"`

  - `"server-side-fallback-2026-06-01"`

  - `"server-side-fallback-2026-07-01"`

  - `"fallback-credit-2026-06-01"`

  - `"fallback-credit-2026-07-01"`

  - `"agent-memory-2026-07-22"`

  - `"mid-conversation-tool-changes-2026-07-01"`

  - `"compact-2026-01-12"`

  - `"computer-use-2025-11-24"`

  - `"mcp-tunnels-2026-06-22"`

  - `"structured-outputs-2025-11-13"`

  - `"task-budgets-2026-03-13"`

  - `"thinking-display-updates-2026-08-18"`

  - `"mid-conversation-output-config-2026-07-01"`

  - `"thinking-binding-controls-2026-08-01"`

  - `"mid-conversation-system-clear-at-2026-08-21"`

  - `"compact-2026-09-04"`

  - `"inline-tools-2026-09-15"`

  - `"mcp-client-2026-09-15"`

  - `"ce-plugins-2026-09-01"`

  - `"spend-limit-reads-2026-09-26"`

  - `"telemetry-destinations-2026-08-11"`

  - `"webhooks-2026-10-07"`

  - `"admin-user-sign-out-2026-10-08"`

  - `"message-threads-2026-08-12"`

  - `"analytics-usage-cost-2026-08-24"`

  - `"experimental-claude-tag-2026-10-21"`

  - `"admin-ip-allowlist-2026-10-22"`

  - `"ce-claude-code-managed-settings-2026-10-06"`

  - `"ce-connectors-2026-09-16"`

  - `"ce-project-tags-2026-10-09"`

  - `"efs-2026-10-01"`

  - `"google-managed-data-controls-2026-09-01"`

  - `"mcp-client-2026-11-21"`

  - `"platform-efs-attestation-2026-11-05"`

  - `"resumption-2026-10-08"`

  - `"thinking-display-titles-2026-12-01"`

  - `"user-profiles-billing-2026-10-01"`

#### Body parameters

- `display_name: optional string or null`

  New human-readable name, 1 to 255 characters. Null clears it.

- `endpoint_url: optional string`

  The new base URL of the destination's OTLP/HTTP endpoint. The same rules as on create apply.

  A change of hostname or port first removes every registered header, so send the headers for the new endpoint in the same request. When the destination has a `traces.endpoint_url`, such a change must also set `traces.endpoint_url` to a URL with the new hostname and port, or to `null`. A change of the path alone keeps the headers.

  maxLength: 2048

- `headers: optional map[string] or null`

  Headers to set or remove. The API merges them into the destination's headers by name.

  Names compare case-insensitively. A string value sets or replaces that header. A `null` value removes it. Headers that you omit don't change. The field itself can't be `null`.

  A request that sets a header value must also include `endpoint_url`. The current URL is accepted.

  The resulting set must stay within the same limits as on create. When the request sets a value, each stored value that it doesn't set counts as 4,096 bytes toward the 16,384-byte limit, because you can't read its real length. So to change one header of a destination that has four or more other headers, send the values of the others again in the same request.

- `state: optional BetaTelemetryDestinationStateParams`

  Whether the destination receives deliveries after the update. The field can't be `null`.

  - `BetaTelemetryDestinationStateEnabledParams object`

    Start deliveries to the telemetry destination again.

    This doesn't reset `delivery_health`.

    - `type: "enabled"`

  - `BetaTelemetryDestinationStateDisabledParams object`

    Stop deliveries to the telemetry destination.

    Spans produced while it is disabled aren't delivered later. A destination that is already disabled keeps its `reason`.

    - `type: "disabled"`

- `traces: optional BetaTelemetryDestinationTracesParams or null`

  The traces settings to change. Omitted settings keep their stored values.

  `null` sets every traces setting to its create default.

  - `content_mode: optional BetaTelemetryDestinationContentMode or null`

    What the exported spans contain. Defaults to `metadata_only` on create.

    On update, `null` sets `metadata_only`.

    - `"metadata_only"`

      The spans contain identifiers, timing, status, token counts, and similar metadata. They don't contain prompt text, completion text, or tool inputs and outputs.

    - `"content"`

      The spans contain the same metadata as `metadata_only`, plus message and tool content.

      An organization with a data-handling restriction, such as under HIPAA, can't choose this mode. The API exports only metadata for such an organization, even to a destination that already has `content`.

  - `enabled: optional boolean`

    Whether the destination receives traces. Defaults to true on create. It cannot be null.

  - `endpoint_url: optional string or null`

    The full URL of your collector's traces endpoint, for a collector that takes traces on a path other than `/v1/traces`. The API posts traces to it exactly as given and appends nothing.

    The same rules as for the destination's `endpoint_url` apply, except that any path is allowed. It must have the same scheme, host, and port as the destination's `endpoint_url`. At most 2,048 characters.

    On create, `null` is the same as leaving it out. On update, `null` removes it. The API then posts traces to the destination's `endpoint_url` with `/v1/traces` appended. A change of this URL alone keeps the registered headers.

    maxLength: 2048

  - `max_content_bytes: optional number or null`

    The most bytes of content that one exported span can contain, from 1 up to the API's maximum. `null` sets no bound, so only the API's maximum applies.

    On create, leaving it out is the same as `null`. The error for a value above the maximum states the maximum.

    format: int32

- `workspaces: optional BetaTelemetryDestinationWorkspacesParams`

  The new workspace scope, in the same form as on create. The field can't be `null`.

  The API refuses an update that changes the type or sends `workspace_ids` while the destination's list has more than 750 workspaces.

  - `BetaTelemetryDestinationWorkspacesAllParams object`

    Cover every workspace of the organization. Doesn't take `workspace_ids`.

    An update that sets `all` empties the destination's workspace list.

    - `type: "all"`

  - `BetaTelemetryDestinationWorkspacesIncludeParams object`

    Cover only the workspaces on the list.

    - `type: "include"`

    - `workspace_ids: optional array of string`

      The IDs of the workspaces on the destination's list (`wrkspc_...`). At most 100 per request.

      On create, these workspaces become the destination's list. If you leave `workspace_ids` out, the list starts empty. If the API refuses one of the IDs, it doesn't create the destination.

      On update, `workspace_ids` replaces the whole list. A workspace that stays on the list keeps its entry and its `created_at`. An empty array empties the list. If you leave `workspace_ids` out and the type stays the same, the list doesn't change. If you leave it out and the type changes, the new list starts empty. After a change to `include` without `workspace_ids`, the destination doesn't cover any workspace until one is added. After a change to `exclude` without `workspace_ids`, it covers every workspace.

      An ID sent more than once is added once. An archived workspace can't be added to a list. An update can keep an archived workspace that is already on the list.

  - `BetaTelemetryDestinationWorkspacesExcludeParams object`

    Cover every workspace of the organization except the workspaces on the list.

    - `type: "exclude"`

    - `workspace_ids: optional array of string`

      The IDs of the workspaces on the destination's list (`wrkspc_...`). At most 100 per request.

      On create, these workspaces become the destination's list. If you leave `workspace_ids` out, the list starts empty. If the API refuses one of the IDs, it doesn't create the destination.

      On update, `workspace_ids` replaces the whole list. A workspace that stays on the list keeps its entry and its `created_at`. An empty array empties the list. If you leave `workspace_ids` out and the type stays the same, the list doesn't change. If you leave it out and the type changes, the new list starts empty. After a change to `include` without `workspace_ids`, the destination doesn't cover any workspace until one is added. After a change to `exclude` without `workspace_ids`, it covers every workspace.

      An ID sent more than once is added once. An archived workspace can't be added to a list. An update can keep an archived workspace that is already on the list.

#### Returns

- `BetaTelemetryDestination object`

  An OpenTelemetry destination: an OTLP/HTTP endpoint, the request headers sent with every delivery to it, what the exported spans contain, and which workspaces it covers. A destination belongs to an organization. A workspace's spans go to every enabled destination that covers it.

  - `type: "telemetry_destination"`

  - `id: string`

    The unique ID of the destination (`tdst_...`).

  - `created_at: string`

    Time the destination was created.

    format: date-time

  - `delivery_health: BetaTelemetryDestinationDeliveryHealth`

    The most recent delivery results for this destination.

    - `traces: BetaTelemetryDestinationSignalDeliveryHealth`

      The most recent results of the deliveries of spans to this destination.

      - `last_error: string or null`

        A message that describes the most recent failed delivery to the destination, or `null` if no delivery has failed yet.

        Examples are `temporary DNS failure`, `TLS failure`, `timeout`, `connection failure`, `invalid address`, `HTTP error (status 503)`, and `redirect (status 301)`. The message is `invalid address` both for a hostname that doesn't exist and for an address that isn't publicly routable. It never contains the endpoint's response body, a header value, a network address, or TLS details.

        `last_error` and `last_error_at` always change together. A later successful delivery doesn't clear them. If `last_success_at` is later than `last_error_at`, a delivery has succeeded since this failure.

        See the [OpenTelemetry export guide](https://platform.claude.com/docs/en/manage-claude/opentelemetry/api?sdk=http#delivery-errors) to learn the likely cause of each error.

      - `last_error_at: string or null`

        Time of the failure that `last_error` describes. Changes together with `last_error`. Null until a delivery first fails.

        format: date-time

      - `last_success_at: string or null`

        Time of the most recent successful delivery to the destination, or `null` if no delivery has succeeded yet.

        format: date-time

  - `display_name: string or null`

    Human-readable name for the destination. Null when none was set.

  - `endpoint_url: string`

    The base URL of the destination's OTLP/HTTP endpoint, exactly as registered.

    The API appends the per-signal path, such as `/v1/traces`, on delivery, unless `traces.endpoint_url` is set.

  - `header_names: array of string`

    Names of the registered request headers. Header values are write-only and are never returned.

  - `state: BetaTelemetryDestinationState`

    Whether the destination receives deliveries.

    - `BetaTelemetryDestinationStateEnabled object`

      The telemetry destination receives the spans of the workspaces that it covers.

      - `type: "enabled"`

    - `BetaTelemetryDestinationStateDisabled object`

      The API doesn't deliver anything to the telemetry destination.

      Spans produced while it is disabled aren't delivered later.

      - `type: "disabled"`

      - `reason: BetaTelemetryDestinationDisabledReason`

        Whether a caller or the API disabled the destination and, when the API did, why. Read-only.

        - `BetaTelemetryDestinationDisabledReasonCaller object`

          A caller disabled the destination with an update that set `state` to `disabled`.

          - `type: "caller"`

        - `BetaTelemetryDestinationDisabledReasonSustainedFailure object`

          The API disabled the destination because deliveries to it failed, with no successful delivery in between, for longer than a threshold that Anthropic configures and that is not part of this contract. The reason is `invalid_address` instead when the most recent failed delivery failed with an invalid address.

          - `type: "sustained_failure"`

        - `BetaTelemetryDestinationDisabledReasonInvalidAddress object`

          The API disabled the destination because deliveries to it failed for longer than the same threshold as for `sustained_failure`, and the most recent failed delivery failed with an invalid address: the DNS answer says that the endpoint's hostname doesn't exist or doesn't have an address, or the address that the API would connect to isn't publicly routable or is reserved, for example a loopback, link-local, private-network, or cloud-metadata address. The API doesn't connect to such an address, and retries the delivery a bounded number of times as it does after a timeout. A timeout or a server failure of the DNS lookup is a temporary DNS failure instead, not an invalid address.

          - `type: "invalid_address"`

        - `BetaTelemetryDestinationDisabledReasonRedirect object`

          The API disabled the destination because the endpoint answered a delivery with a 3xx status. Redirects are never followed, and one such answer disables the destination at once.

          - `type: "redirect"`

  - `traces: BetaTelemetryDestinationTraces`

    The destination's settings for the traces it receives.

    - `content_mode: BetaTelemetryDestinationContentMode`

      What the exported spans contain.

      - `"metadata_only"`

        The spans contain identifiers, timing, status, token counts, and similar metadata. They don't contain prompt text, completion text, or tool inputs and outputs.

      - `"content"`

        The spans contain the same metadata as `metadata_only`, plus message and tool content.

        An organization with a data-handling restriction, such as under HIPAA, can't choose this mode. The API exports only metadata for such an organization, even to a destination that already has `content`.

    - `enabled: boolean`

      Whether the destination receives traces. A destination whose `enabled` is false keeps its other settings.

    - `endpoint_url: string or null`

      The full URL that the API posts traces to, exactly as registered, or `null` if the destination doesn't have one.

      When it is `null`, the API posts traces to the destination's `endpoint_url` with `/v1/traces` appended.

    - `max_content_bytes: number or null`

      The most bytes of content that one exported span can contain, or `null` if only the API's maximum applies.

      Content means model prompts and responses, and tool inputs and outputs. The API shortens longer content to this size before it delivers the span. A destination whose `content_mode` is `metadata_only` keeps this value. It applies once `content_mode` is `content`.

      format: int32

  - `updated_at: string`

    Time of the last change to the destination's configuration or state. Changes to `delivery_health` don't change it.

    An update that sets a header value always changes it, even when the value is the same as before. Adding or removing a single workspace on the destination's list doesn't change it. An update that changes the list does.

    format: date-time

  - `workspaces: BetaTelemetryDestinationWorkspaces`

    Which of the organization's workspaces the destination covers.

    - `BetaTelemetryDestinationWorkspacesAll object`

      The destination covers every workspace of the organization, including the default workspace, archived workspaces, and workspaces created later. It doesn't have a list.

      - `type: "all"`

    - `BetaTelemetryDestinationWorkspacesInclude object`

      The destination covers the workspaces on its list, and no others.

      - `type: "include"`

    - `BetaTelemetryDestinationWorkspacesExclude object`

      The destination covers every workspace of the organization except the workspaces on its list. A workspace created later is covered until it is added to the list.

      - `type: "exclude"`

#### Example

```bash
curl https://api.anthropic.com/v1/organizations/telemetry_destinations/$DESTINATION_ID \
    -H 'Content-Type: application/json' \
    -H 'anthropic-version: 2026-10-21' \
    -H "Authorization: Bearer $ANTHROPIC_API_KEY" \
    -d '{}'
```

##### Response (200)

```json
{
  "id": "id",
  "created_at": "2019-12-27T18:11:19.117Z",
  "delivery_health": {
    "traces": {
      "last_error": "last_error",
      "last_error_at": "2019-12-27T18:11:19.117Z",
      "last_success_at": "2019-12-27T18:11:19.117Z"
    }
  },
  "display_name": "display_name",
  "endpoint_url": "endpoint_url",
  "header_names": [
    "string"
  ],
  "state": {
    "type": "enabled"
  },
  "traces": {
    "content_mode": "metadata_only",
    "enabled": true,
    "endpoint_url": "endpoint_url",
    "max_content_bytes": 0
  },
  "type": "telemetry_destination",
  "updated_at": "2019-12-27T18:11:19.117Z",
  "workspaces": {
    "type": "all"
  }
}
```

#### Example (Claude Platform on AWS)

```bash
curl https://aws-external-anthropic.$AWS_REGION.api.aws/v1/organizations/telemetry_destinations/$DESTINATION_ID \
    -H 'Content-Type: application/json' \
    -H 'anthropic-version: 2026-10-21' \
    --aws-sigv4 "aws:amz:$AWS_REGION:aws-external-anthropic" \
    --user "$AWS_ACCESS_KEY_ID:$AWS_SECRET_ACCESS_KEY" \
    -H "x-amz-security-token: $AWS_SESSION_TOKEN" \
    -H "anthropic-workspace-id: $ANTHROPIC_AWS_WORKSPACE_ID" \
    -d '{}'
```

#### Example (Google Cloud, Anthropic managed)

```bash
curl https://claude.googleapis.com/v1/projects/$ANTHROPIC_GOOGLE_CLOUD_PROJECT/locations/global/claudeOrganization/invoke/v1/organizations/telemetry_destinations/$DESTINATION_ID \
    -H 'Content-Type: application/json' \
    -H 'anthropic-version: 2026-10-21' \
    -H "Authorization: Bearer $(gcloud auth application-default print-access-token)" \
    -d '{}'
```

### Delete a Telemetry Destination

**DELETE** `/v1/organizations/telemetry_destinations/{destination_id}`

Delete a destination and its workspace list.

The API stops sending spans to the destination. The spans of the workspaces it covered still go to the other destinations that cover them. A deleted destination can't be read, listed, or restored.

See the [OpenTelemetry export guide](https://platform.claude.com/docs/en/manage-claude/opentelemetry/api?sdk=http#delivery-and-health) to learn more about managing a destination.

#### Path parameters

- `destination_id: string`

  ID of the destination (`tdst_...`).

#### Headers

- `"anthropic-version": optional string`

  The version of the Claude API you want to use.

  Read more about versioning and our version history [here](https://platform.claude.com/docs/en/api/versioning?sdk=http).

- `"anthropic-beta": optional array of AnthropicBeta`

  Optional header to specify the beta version(s) you want to use.

  - `string`

  - `"computer-use-2024-10-22"`

  - `"computer-use-2025-01-24"`

  - `"output-128k-2025-02-19"`

  - `"mcp-client-2025-04-04"`

  - `"mcp-client-2025-11-20"`

  - `"dev-full-thinking-2025-05-14"`

  - `"interleaved-thinking-2025-05-14"`

  - `"code-execution-2025-05-22"`

  - `"context-1m-2025-08-07"`

  - `"context-management-2025-06-27"`

  - `"model-context-window-exceeded-2025-08-26"`

  - `"fast-mode-2026-02-01"`

  - `"output-300k-2026-03-24"`

  - `"user-profiles-2026-03-24"`

  - `"user-profiles-2026-08-18"`

  - `"user-profiles-2026-09-04"`

  - `"advisor-tool-2026-03-01"`

  - `"managed-agents-2026-04-01"`

  - `"dreaming-2026-04-21"`

  - `"thinking-token-count-2026-05-13"`

  - `"server-side-fallback-2026-06-01"`

  - `"server-side-fallback-2026-07-01"`

  - `"fallback-credit-2026-06-01"`

  - `"fallback-credit-2026-07-01"`

  - `"agent-memory-2026-07-22"`

  - `"mid-conversation-tool-changes-2026-07-01"`

  - `"compact-2026-01-12"`

  - `"computer-use-2025-11-24"`

  - `"mcp-tunnels-2026-06-22"`

  - `"structured-outputs-2025-11-13"`

  - `"task-budgets-2026-03-13"`

  - `"thinking-display-updates-2026-08-18"`

  - `"mid-conversation-output-config-2026-07-01"`

  - `"thinking-binding-controls-2026-08-01"`

  - `"mid-conversation-system-clear-at-2026-08-21"`

  - `"compact-2026-09-04"`

  - `"inline-tools-2026-09-15"`

  - `"mcp-client-2026-09-15"`

  - `"ce-plugins-2026-09-01"`

  - `"spend-limit-reads-2026-09-26"`

  - `"telemetry-destinations-2026-08-11"`

  - `"webhooks-2026-10-07"`

  - `"admin-user-sign-out-2026-10-08"`

  - `"message-threads-2026-08-12"`

  - `"analytics-usage-cost-2026-08-24"`

  - `"experimental-claude-tag-2026-10-21"`

  - `"admin-ip-allowlist-2026-10-22"`

  - `"ce-claude-code-managed-settings-2026-10-06"`

  - `"ce-connectors-2026-09-16"`

  - `"ce-project-tags-2026-10-09"`

  - `"efs-2026-10-01"`

  - `"google-managed-data-controls-2026-09-01"`

  - `"mcp-client-2026-11-21"`

  - `"platform-efs-attestation-2026-11-05"`

  - `"resumption-2026-10-08"`

  - `"thinking-display-titles-2026-12-01"`

  - `"user-profiles-billing-2026-10-01"`

#### Returns

- `BetaDeletedTelemetryDestination object`

  Confirmation that a destination was deleted.

  - `type: "telemetry_destination_deleted"`

  - `telemetry_destination_id: string`

    ID of the deleted destination (`tdst_...`).

#### Example

```bash
curl https://api.anthropic.com/v1/organizations/telemetry_destinations/$DESTINATION_ID \
    -X DELETE \
    -H 'anthropic-version: 2026-10-21' \
    -H "Authorization: Bearer $ANTHROPIC_API_KEY"
```

##### Response (200)

```json
{
  "telemetry_destination_id": "telemetry_destination_id",
  "type": "telemetry_destination_deleted"
}
```

#### Example (Claude Platform on AWS)

```bash
curl https://aws-external-anthropic.$AWS_REGION.api.aws/v1/organizations/telemetry_destinations/$DESTINATION_ID \
    -X DELETE \
    -H 'anthropic-version: 2026-10-21' \
    --aws-sigv4 "aws:amz:$AWS_REGION:aws-external-anthropic" \
    --user "$AWS_ACCESS_KEY_ID:$AWS_SECRET_ACCESS_KEY" \
    -H "x-amz-security-token: $AWS_SESSION_TOKEN" \
    -H "anthropic-workspace-id: $ANTHROPIC_AWS_WORKSPACE_ID"
```

#### Example (Google Cloud, Anthropic managed)

```bash
curl https://claude.googleapis.com/v1/projects/$ANTHROPIC_GOOGLE_CLOUD_PROJECT/locations/global/claudeOrganization/invoke/v1/organizations/telemetry_destinations/$DESTINATION_ID \
    -X DELETE \
    -H 'anthropic-version: 2026-10-21' \
    -H "Authorization: Bearer $(gcloud auth application-default print-access-token)"
```

### Test a Telemetry Destination

**POST** `/v1/organizations/telemetry_destinations/{destination_id}/test`

Send one test span, named `anthropic.test`, to the destination with its registered headers, once and without retries, and report the destination's answer. The response is 200 whether or not the destination answered with a 2xx status: its `result` has the type `success`, or the type `failure` and the reason in `error`. The destination's configuration, `state` and `delivery_health` do not change. A disabled destination can be tested too. Wait 10 seconds between tests of one destination; a request that comes sooner may be answered with status 429.

#### Path parameters

- `destination_id: string`

  ID of the destination to test (starts with `tdst_`).

#### Headers

- `"anthropic-version": optional string`

  The version of the Claude API you want to use.

  Read more about versioning and our version history [here](https://platform.claude.com/docs/en/api/versioning?sdk=http).

- `"anthropic-beta": optional array of AnthropicBeta`

  Optional header to specify the beta version(s) you want to use.

  - `string`

  - `"computer-use-2024-10-22"`

  - `"computer-use-2025-01-24"`

  - `"output-128k-2025-02-19"`

  - `"mcp-client-2025-04-04"`

  - `"mcp-client-2025-11-20"`

  - `"dev-full-thinking-2025-05-14"`

  - `"interleaved-thinking-2025-05-14"`

  - `"code-execution-2025-05-22"`

  - `"context-1m-2025-08-07"`

  - `"context-management-2025-06-27"`

  - `"model-context-window-exceeded-2025-08-26"`

  - `"fast-mode-2026-02-01"`

  - `"output-300k-2026-03-24"`

  - `"user-profiles-2026-03-24"`

  - `"user-profiles-2026-08-18"`

  - `"user-profiles-2026-09-04"`

  - `"advisor-tool-2026-03-01"`

  - `"managed-agents-2026-04-01"`

  - `"dreaming-2026-04-21"`

  - `"thinking-token-count-2026-05-13"`

  - `"server-side-fallback-2026-06-01"`

  - `"server-side-fallback-2026-07-01"`

  - `"fallback-credit-2026-06-01"`

  - `"fallback-credit-2026-07-01"`

  - `"agent-memory-2026-07-22"`

  - `"mid-conversation-tool-changes-2026-07-01"`

  - `"compact-2026-01-12"`

  - `"computer-use-2025-11-24"`

  - `"mcp-tunnels-2026-06-22"`

  - `"structured-outputs-2025-11-13"`

  - `"task-budgets-2026-03-13"`

  - `"thinking-display-updates-2026-08-18"`

  - `"mid-conversation-output-config-2026-07-01"`

  - `"thinking-binding-controls-2026-08-01"`

  - `"mid-conversation-system-clear-at-2026-08-21"`

  - `"compact-2026-09-04"`

  - `"inline-tools-2026-09-15"`

  - `"mcp-client-2026-09-15"`

  - `"ce-plugins-2026-09-01"`

  - `"spend-limit-reads-2026-09-26"`

  - `"telemetry-destinations-2026-08-11"`

  - `"webhooks-2026-10-07"`

  - `"admin-user-sign-out-2026-10-08"`

  - `"message-threads-2026-08-12"`

  - `"analytics-usage-cost-2026-08-24"`

  - `"experimental-claude-tag-2026-10-21"`

  - `"admin-ip-allowlist-2026-10-22"`

  - `"ce-claude-code-managed-settings-2026-10-06"`

  - `"ce-connectors-2026-09-16"`

  - `"ce-project-tags-2026-10-09"`

  - `"efs-2026-10-01"`

  - `"google-managed-data-controls-2026-09-01"`

  - `"mcp-client-2026-11-21"`

  - `"platform-efs-attestation-2026-11-05"`

  - `"resumption-2026-10-08"`

  - `"thinking-display-titles-2026-12-01"`

  - `"user-profiles-billing-2026-10-01"`

#### Returns

- `BetaTelemetryDestinationTestResponse object`

  The result of one test span sent to a destination.

  - `type: "telemetry_destination_test"`

  - `result: BetaTelemetryDestinationTestResult`

    How the test went: `success` when the destination answered with a 2xx status, else `failure` with the reason.

    - `BetaTelemetryDestinationTestSuccess object`

      The destination answered the test span with a 2xx status.

      - `type: "success"`

    - `BetaTelemetryDestinationTestFailure object`

      The test span was not delivered.

      - `type: "failure"`

      - `error: string`

        A message that describes why the test span was not delivered, including the HTTP status code when the destination returned one. Examples: `HTTP error (status 403)`, `timeout`, `TLS failure`. It has the same form as the destination's `delivery_health.last_error` and never contains the destination's response body, any header value, a network address, or TLS details.

#### Example

```bash
curl https://api.anthropic.com/v1/organizations/telemetry_destinations/$DESTINATION_ID/test \
    -X POST \
    -H 'Content-Length: 0' \
    -H 'anthropic-version: 2026-10-21' \
    -H "Authorization: Bearer $ANTHROPIC_API_KEY"
```

##### Response (200)

```json
{
  "result": {
    "type": "success"
  },
  "type": "telemetry_destination_test"
}
```

#### Example (Claude Platform on AWS)

```bash
curl https://aws-external-anthropic.$AWS_REGION.api.aws/v1/organizations/telemetry_destinations/$DESTINATION_ID/test \
    -X POST \
    -H 'anthropic-version: 2026-10-21' \
    --aws-sigv4 "aws:amz:$AWS_REGION:aws-external-anthropic" \
    --user "$AWS_ACCESS_KEY_ID:$AWS_SECRET_ACCESS_KEY" \
    -H "x-amz-security-token: $AWS_SESSION_TOKEN" \
    -H "anthropic-workspace-id: $ANTHROPIC_AWS_WORKSPACE_ID"
```

#### Example (Google Cloud, Anthropic managed)

```bash
curl https://claude.googleapis.com/v1/projects/$ANTHROPIC_GOOGLE_CLOUD_PROJECT/locations/global/claudeOrganization/invoke/v1/organizations/telemetry_destinations/$DESTINATION_ID/test \
    -X POST \
    -H 'Content-Length: 0' \
    -H 'anthropic-version: 2026-10-21' \
    -H "Authorization: Bearer $(gcloud auth application-default print-access-token)"
```

## Organization › Telemetry Destinations › Workspaces

### List Telemetry Destination Workspaces

**GET** `/v1/organizations/telemetry_destinations/{destination_id}/workspaces`

List the workspaces on a destination's workspace list, newest entry first.

A destination whose `workspaces.type` is `all` doesn't have a list, so its page is empty. The list includes archived workspaces.

See the [OpenTelemetry export guide](https://platform.claude.com/docs/en/manage-claude/opentelemetry/api?sdk=http#choose-workspaces-for-a-destination) to learn more about choosing the workspaces of a destination.

#### Path parameters

- `destination_id: string`

  ID of the destination (`tdst_...`).

#### Query parameters

- `limit: optional number`

  Number of entries to return per page, between 1 and 1,000. Defaults to 20.

  format: int32

- `page: optional string`

  Opaque cursor from a previous response's `next_page`. Leave it out to get the first page.

#### Headers

- `"anthropic-version": optional string`

  The version of the Claude API you want to use.

  Read more about versioning and our version history [here](https://platform.claude.com/docs/en/api/versioning?sdk=http).

- `"anthropic-beta": optional array of AnthropicBeta`

  Optional header to specify the beta version(s) you want to use.

  - `string`

  - `"computer-use-2024-10-22"`

  - `"computer-use-2025-01-24"`

  - `"output-128k-2025-02-19"`

  - `"mcp-client-2025-04-04"`

  - `"mcp-client-2025-11-20"`

  - `"dev-full-thinking-2025-05-14"`

  - `"interleaved-thinking-2025-05-14"`

  - `"code-execution-2025-05-22"`

  - `"context-1m-2025-08-07"`

  - `"context-management-2025-06-27"`

  - `"model-context-window-exceeded-2025-08-26"`

  - `"fast-mode-2026-02-01"`

  - `"output-300k-2026-03-24"`

  - `"user-profiles-2026-03-24"`

  - `"user-profiles-2026-08-18"`

  - `"user-profiles-2026-09-04"`

  - `"advisor-tool-2026-03-01"`

  - `"managed-agents-2026-04-01"`

  - `"dreaming-2026-04-21"`

  - `"thinking-token-count-2026-05-13"`

  - `"server-side-fallback-2026-06-01"`

  - `"server-side-fallback-2026-07-01"`

  - `"fallback-credit-2026-06-01"`

  - `"fallback-credit-2026-07-01"`

  - `"agent-memory-2026-07-22"`

  - `"mid-conversation-tool-changes-2026-07-01"`

  - `"compact-2026-01-12"`

  - `"computer-use-2025-11-24"`

  - `"mcp-tunnels-2026-06-22"`

  - `"structured-outputs-2025-11-13"`

  - `"task-budgets-2026-03-13"`

  - `"thinking-display-updates-2026-08-18"`

  - `"mid-conversation-output-config-2026-07-01"`

  - `"thinking-binding-controls-2026-08-01"`

  - `"mid-conversation-system-clear-at-2026-08-21"`

  - `"compact-2026-09-04"`

  - `"inline-tools-2026-09-15"`

  - `"mcp-client-2026-09-15"`

  - `"ce-plugins-2026-09-01"`

  - `"spend-limit-reads-2026-09-26"`

  - `"telemetry-destinations-2026-08-11"`

  - `"webhooks-2026-10-07"`

  - `"admin-user-sign-out-2026-10-08"`

  - `"message-threads-2026-08-12"`

  - `"analytics-usage-cost-2026-08-24"`

  - `"experimental-claude-tag-2026-10-21"`

  - `"admin-ip-allowlist-2026-10-22"`

  - `"ce-claude-code-managed-settings-2026-10-06"`

  - `"ce-connectors-2026-09-16"`

  - `"ce-project-tags-2026-10-09"`

  - `"efs-2026-10-01"`

  - `"google-managed-data-controls-2026-09-01"`

  - `"mcp-client-2026-11-21"`

  - `"platform-efs-attestation-2026-11-05"`

  - `"resumption-2026-10-08"`

  - `"thinking-display-titles-2026-12-01"`

  - `"user-profiles-billing-2026-10-01"`

#### Returns

- `data: array of BetaTelemetryDestinationWorkspace`

  Entries on this page, newest first.

  - `type: "telemetry_destination_workspace"`

  - `created_at: string`

    Time the workspace was added to the list.

    format: date-time

  - `telemetry_destination_id: string`

    ID of the telemetry destination (`tdst_...`).

  - `workspace_id: string`

    ID of the workspace (`wrkspc_...`).

- `next_page: string or null`

  Cursor for the next page. Null on the last page.

#### Example

```bash
curl https://api.anthropic.com/v1/organizations/telemetry_destinations/$DESTINATION_ID/workspaces \
    -H 'anthropic-version: 2026-10-21' \
    -H "Authorization: Bearer $ANTHROPIC_API_KEY"
```

##### Response (200)

```json
{
  "data": [
    {
      "created_at": "2019-12-27T18:11:19.117Z",
      "telemetry_destination_id": "telemetry_destination_id",
      "type": "telemetry_destination_workspace",
      "workspace_id": "workspace_id"
    }
  ],
  "next_page": "next_page"
}
```

#### Example (Claude Platform on AWS)

```bash
curl https://aws-external-anthropic.$AWS_REGION.api.aws/v1/organizations/telemetry_destinations/$DESTINATION_ID/workspaces \
    -H 'anthropic-version: 2026-10-21' \
    --aws-sigv4 "aws:amz:$AWS_REGION:aws-external-anthropic" \
    --user "$AWS_ACCESS_KEY_ID:$AWS_SECRET_ACCESS_KEY" \
    -H "x-amz-security-token: $AWS_SESSION_TOKEN" \
    -H "anthropic-workspace-id: $ANTHROPIC_AWS_WORKSPACE_ID"
```

#### Example (Google Cloud, Anthropic managed)

```bash
curl https://claude.googleapis.com/v1/projects/$ANTHROPIC_GOOGLE_CLOUD_PROJECT/locations/global/claudeOrganization/invoke/v1/organizations/telemetry_destinations/$DESTINATION_ID/workspaces \
    -H 'anthropic-version: 2026-10-21' \
    -H "Authorization: Bearer $(gcloud auth application-default print-access-token)"
```

### Add a Telemetry Destination Workspace

**POST** `/v1/organizations/telemetry_destinations/{destination_id}/workspaces/{workspace_id}`

Add one workspace to a destination's workspace list.

Under `include` the workspace's spans start going to the destination. Under `exclude` they stop. A list holds at most 1,000 workspaces.

Adding a workspace that is already on the list changes nothing and returns the existing entry. An archived workspace that isn't on the list yet can't be added. A destination whose `workspaces.type` is `all` doesn't have a list, so the API returns 400. To change which workspaces such a destination covers, update its `workspaces`.

See the [OpenTelemetry export guide](https://platform.claude.com/docs/en/manage-claude/opentelemetry/api?sdk=http#choose-workspaces-for-a-destination) to learn more about choosing the workspaces of a destination.

#### Path parameters

- `destination_id: string`

  ID of the destination (`tdst_...`).

- `workspace_id: string`

  ID of the workspace to add (`wrkspc_...`).

#### Headers

- `"anthropic-version": optional string`

  The version of the Claude API you want to use.

  Read more about versioning and our version history [here](https://platform.claude.com/docs/en/api/versioning?sdk=http).

- `"anthropic-beta": optional array of AnthropicBeta`

  Optional header to specify the beta version(s) you want to use.

  - `string`

  - `"computer-use-2024-10-22"`

  - `"computer-use-2025-01-24"`

  - `"output-128k-2025-02-19"`

  - `"mcp-client-2025-04-04"`

  - `"mcp-client-2025-11-20"`

  - `"dev-full-thinking-2025-05-14"`

  - `"interleaved-thinking-2025-05-14"`

  - `"code-execution-2025-05-22"`

  - `"context-1m-2025-08-07"`

  - `"context-management-2025-06-27"`

  - `"model-context-window-exceeded-2025-08-26"`

  - `"fast-mode-2026-02-01"`

  - `"output-300k-2026-03-24"`

  - `"user-profiles-2026-03-24"`

  - `"user-profiles-2026-08-18"`

  - `"user-profiles-2026-09-04"`

  - `"advisor-tool-2026-03-01"`

  - `"managed-agents-2026-04-01"`

  - `"dreaming-2026-04-21"`

  - `"thinking-token-count-2026-05-13"`

  - `"server-side-fallback-2026-06-01"`

  - `"server-side-fallback-2026-07-01"`

  - `"fallback-credit-2026-06-01"`

  - `"fallback-credit-2026-07-01"`

  - `"agent-memory-2026-07-22"`

  - `"mid-conversation-tool-changes-2026-07-01"`

  - `"compact-2026-01-12"`

  - `"computer-use-2025-11-24"`

  - `"mcp-tunnels-2026-06-22"`

  - `"structured-outputs-2025-11-13"`

  - `"task-budgets-2026-03-13"`

  - `"thinking-display-updates-2026-08-18"`

  - `"mid-conversation-output-config-2026-07-01"`

  - `"thinking-binding-controls-2026-08-01"`

  - `"mid-conversation-system-clear-at-2026-08-21"`

  - `"compact-2026-09-04"`

  - `"inline-tools-2026-09-15"`

  - `"mcp-client-2026-09-15"`

  - `"ce-plugins-2026-09-01"`

  - `"spend-limit-reads-2026-09-26"`

  - `"telemetry-destinations-2026-08-11"`

  - `"webhooks-2026-10-07"`

  - `"admin-user-sign-out-2026-10-08"`

  - `"message-threads-2026-08-12"`

  - `"analytics-usage-cost-2026-08-24"`

  - `"experimental-claude-tag-2026-10-21"`

  - `"admin-ip-allowlist-2026-10-22"`

  - `"ce-claude-code-managed-settings-2026-10-06"`

  - `"ce-connectors-2026-09-16"`

  - `"ce-project-tags-2026-10-09"`

  - `"efs-2026-10-01"`

  - `"google-managed-data-controls-2026-09-01"`

  - `"mcp-client-2026-11-21"`

  - `"platform-efs-attestation-2026-11-05"`

  - `"resumption-2026-10-08"`

  - `"thinking-display-titles-2026-12-01"`

  - `"user-profiles-billing-2026-10-01"`

#### Returns

- `BetaTelemetryDestinationWorkspace object`

  A workspace on a telemetry destination's workspace list.

  Under `include`, the destination covers the workspace. Under `exclude`, the destination covers every workspace except this one. The entry doesn't have an `id`. Its `telemetry_destination_id` and `workspace_id` together identify it.

  - `type: "telemetry_destination_workspace"`

  - `created_at: string`

    Time the workspace was added to the list.

    format: date-time

  - `telemetry_destination_id: string`

    ID of the telemetry destination (`tdst_...`).

  - `workspace_id: string`

    ID of the workspace (`wrkspc_...`).

#### Example

```bash
curl https://api.anthropic.com/v1/organizations/telemetry_destinations/$DESTINATION_ID/workspaces/$WORKSPACE_ID \
    -X POST \
    -H 'Content-Length: 0' \
    -H 'anthropic-version: 2026-10-21' \
    -H "Authorization: Bearer $ANTHROPIC_API_KEY"
```

##### Response (200)

```json
{
  "created_at": "2019-12-27T18:11:19.117Z",
  "telemetry_destination_id": "telemetry_destination_id",
  "type": "telemetry_destination_workspace",
  "workspace_id": "workspace_id"
}
```

#### Example (Claude Platform on AWS)

```bash
curl https://aws-external-anthropic.$AWS_REGION.api.aws/v1/organizations/telemetry_destinations/$DESTINATION_ID/workspaces/$WORKSPACE_ID \
    -X POST \
    -H 'anthropic-version: 2026-10-21' \
    --aws-sigv4 "aws:amz:$AWS_REGION:aws-external-anthropic" \
    --user "$AWS_ACCESS_KEY_ID:$AWS_SECRET_ACCESS_KEY" \
    -H "x-amz-security-token: $AWS_SESSION_TOKEN" \
    -H "anthropic-workspace-id: $ANTHROPIC_AWS_WORKSPACE_ID"
```

#### Example (Google Cloud, Anthropic managed)

```bash
curl https://claude.googleapis.com/v1/projects/$ANTHROPIC_GOOGLE_CLOUD_PROJECT/locations/global/claudeOrganization/invoke/v1/organizations/telemetry_destinations/$DESTINATION_ID/workspaces/$WORKSPACE_ID \
    -X POST \
    -H 'Content-Length: 0' \
    -H 'anthropic-version: 2026-10-21' \
    -H "Authorization: Bearer $(gcloud auth application-default print-access-token)"
```

### Remove a Telemetry Destination Workspace

**DELETE** `/v1/organizations/telemetry_destinations/{destination_id}/workspaces/{workspace_id}`

Remove one workspace from a destination's workspace list.

Under `include` the workspace's spans stop going to the destination. Under `exclude` they start. An archived workspace can be removed too.

The API returns 404 when the workspace isn't on the list. A destination whose `workspaces.type` is `all` doesn't have a list, so the API returns 400.

See the [OpenTelemetry export guide](https://platform.claude.com/docs/en/manage-claude/opentelemetry/api?sdk=http#choose-workspaces-for-a-destination) to learn more about choosing the workspaces of a destination.

#### Path parameters

- `destination_id: string`

  ID of the destination (`tdst_...`).

- `workspace_id: string`

  ID of the workspace to remove (`wrkspc_...`).

#### Headers

- `"anthropic-version": optional string`

  The version of the Claude API you want to use.

  Read more about versioning and our version history [here](https://platform.claude.com/docs/en/api/versioning?sdk=http).

- `"anthropic-beta": optional array of AnthropicBeta`

  Optional header to specify the beta version(s) you want to use.

  - `string`

  - `"computer-use-2024-10-22"`

  - `"computer-use-2025-01-24"`

  - `"output-128k-2025-02-19"`

  - `"mcp-client-2025-04-04"`

  - `"mcp-client-2025-11-20"`

  - `"dev-full-thinking-2025-05-14"`

  - `"interleaved-thinking-2025-05-14"`

  - `"code-execution-2025-05-22"`

  - `"context-1m-2025-08-07"`

  - `"context-management-2025-06-27"`

  - `"model-context-window-exceeded-2025-08-26"`

  - `"fast-mode-2026-02-01"`

  - `"output-300k-2026-03-24"`

  - `"user-profiles-2026-03-24"`

  - `"user-profiles-2026-08-18"`

  - `"user-profiles-2026-09-04"`

  - `"advisor-tool-2026-03-01"`

  - `"managed-agents-2026-04-01"`

  - `"dreaming-2026-04-21"`

  - `"thinking-token-count-2026-05-13"`

  - `"server-side-fallback-2026-06-01"`

  - `"server-side-fallback-2026-07-01"`

  - `"fallback-credit-2026-06-01"`

  - `"fallback-credit-2026-07-01"`

  - `"agent-memory-2026-07-22"`

  - `"mid-conversation-tool-changes-2026-07-01"`

  - `"compact-2026-01-12"`

  - `"computer-use-2025-11-24"`

  - `"mcp-tunnels-2026-06-22"`

  - `"structured-outputs-2025-11-13"`

  - `"task-budgets-2026-03-13"`

  - `"thinking-display-updates-2026-08-18"`

  - `"mid-conversation-output-config-2026-07-01"`

  - `"thinking-binding-controls-2026-08-01"`

  - `"mid-conversation-system-clear-at-2026-08-21"`

  - `"compact-2026-09-04"`

  - `"inline-tools-2026-09-15"`

  - `"mcp-client-2026-09-15"`

  - `"ce-plugins-2026-09-01"`

  - `"spend-limit-reads-2026-09-26"`

  - `"telemetry-destinations-2026-08-11"`

  - `"webhooks-2026-10-07"`

  - `"admin-user-sign-out-2026-10-08"`

  - `"message-threads-2026-08-12"`

  - `"analytics-usage-cost-2026-08-24"`

  - `"experimental-claude-tag-2026-10-21"`

  - `"admin-ip-allowlist-2026-10-22"`

  - `"ce-claude-code-managed-settings-2026-10-06"`

  - `"ce-connectors-2026-09-16"`

  - `"ce-project-tags-2026-10-09"`

  - `"efs-2026-10-01"`

  - `"google-managed-data-controls-2026-09-01"`

  - `"mcp-client-2026-11-21"`

  - `"platform-efs-attestation-2026-11-05"`

  - `"resumption-2026-10-08"`

  - `"thinking-display-titles-2026-12-01"`

  - `"user-profiles-billing-2026-10-01"`

#### Returns

- `BetaDeletedTelemetryDestinationWorkspace object`

  Confirmation that a workspace was removed from a destination's list.

  - `type: "telemetry_destination_workspace_deleted"`

  - `telemetry_destination_id: string`

    ID of the telemetry destination (`tdst_...`).

  - `workspace_id: string`

    ID of the workspace that was removed (`wrkspc_...`).

#### Example

```bash
curl https://api.anthropic.com/v1/organizations/telemetry_destinations/$DESTINATION_ID/workspaces/$WORKSPACE_ID \
    -X DELETE \
    -H 'anthropic-version: 2026-10-21' \
    -H "Authorization: Bearer $ANTHROPIC_API_KEY"
```

##### Response (200)

```json
{
  "telemetry_destination_id": "telemetry_destination_id",
  "type": "telemetry_destination_workspace_deleted",
  "workspace_id": "workspace_id"
}
```

#### Example (Claude Platform on AWS)

```bash
curl https://aws-external-anthropic.$AWS_REGION.api.aws/v1/organizations/telemetry_destinations/$DESTINATION_ID/workspaces/$WORKSPACE_ID \
    -X DELETE \
    -H 'anthropic-version: 2026-10-21' \
    --aws-sigv4 "aws:amz:$AWS_REGION:aws-external-anthropic" \
    --user "$AWS_ACCESS_KEY_ID:$AWS_SECRET_ACCESS_KEY" \
    -H "x-amz-security-token: $AWS_SESSION_TOKEN" \
    -H "anthropic-workspace-id: $ANTHROPIC_AWS_WORKSPACE_ID"
```

#### Example (Google Cloud, Anthropic managed)

```bash
curl https://claude.googleapis.com/v1/projects/$ANTHROPIC_GOOGLE_CLOUD_PROJECT/locations/global/claudeOrganization/invoke/v1/organizations/telemetry_destinations/$DESTINATION_ID/workspaces/$WORKSPACE_ID \
    -X DELETE \
    -H 'anthropic-version: 2026-10-21' \
    -H "Authorization: Bearer $(gcloud auth application-default print-access-token)"
```

## Organization › Webhooks

### Create Organization Webhook Endpoint

**POST** `/v1/organizations/webhooks`

Create an organization webhook endpoint.

An organization webhook endpoint belongs to the organization rather than to one of its workspaces. An organization can have at most 32 organization
webhook endpoints, enabled or disabled.

The response includes the endpoint's signing secret. No read returns it, so store
it when you receive it.

Every request must include the beta header `anthropic-beta: webhooks-2026-10-07`. A request without it returns `404`, exactly as if this API did not exist. Anthropic turns organization webhook endpoints on for each organization; until yours is on, requests also return `404`. Organization webhook endpoints are in beta and are not available to organizations with HIPAA readiness enabled.

#### Headers

- `"anthropic-version": optional string`

  The version of the Claude API you want to use.

  Read more about versioning and our version history [here](https://platform.claude.com/docs/en/api/versioning?sdk=http).

- `"anthropic-beta": array of AnthropicBeta`

  This endpoint is in beta: requests must send `webhooks-2026-10-07` in this header.

  - `string`

  - `"computer-use-2024-10-22"`

  - `"computer-use-2025-01-24"`

  - `"output-128k-2025-02-19"`

  - `"mcp-client-2025-04-04"`

  - `"mcp-client-2025-11-20"`

  - `"dev-full-thinking-2025-05-14"`

  - `"interleaved-thinking-2025-05-14"`

  - `"code-execution-2025-05-22"`

  - `"context-1m-2025-08-07"`

  - `"context-management-2025-06-27"`

  - `"model-context-window-exceeded-2025-08-26"`

  - `"fast-mode-2026-02-01"`

  - `"output-300k-2026-03-24"`

  - `"user-profiles-2026-03-24"`

  - `"user-profiles-2026-08-18"`

  - `"user-profiles-2026-09-04"`

  - `"advisor-tool-2026-03-01"`

  - `"managed-agents-2026-04-01"`

  - `"dreaming-2026-04-21"`

  - `"thinking-token-count-2026-05-13"`

  - `"server-side-fallback-2026-06-01"`

  - `"server-side-fallback-2026-07-01"`

  - `"fallback-credit-2026-06-01"`

  - `"fallback-credit-2026-07-01"`

  - `"agent-memory-2026-07-22"`

  - `"mid-conversation-tool-changes-2026-07-01"`

  - `"compact-2026-01-12"`

  - `"computer-use-2025-11-24"`

  - `"mcp-tunnels-2026-06-22"`

  - `"structured-outputs-2025-11-13"`

  - `"task-budgets-2026-03-13"`

  - `"thinking-display-updates-2026-08-18"`

  - `"mid-conversation-output-config-2026-07-01"`

  - `"thinking-binding-controls-2026-08-01"`

  - `"mid-conversation-system-clear-at-2026-08-21"`

  - `"compact-2026-09-04"`

  - `"inline-tools-2026-09-15"`

  - `"mcp-client-2026-09-15"`

  - `"ce-plugins-2026-09-01"`

  - `"spend-limit-reads-2026-09-26"`

  - `"telemetry-destinations-2026-08-11"`

  - `"webhooks-2026-10-07"`

  - `"admin-user-sign-out-2026-10-08"`

  - `"message-threads-2026-08-12"`

  - `"analytics-usage-cost-2026-08-24"`

  - `"experimental-claude-tag-2026-10-21"`

  - `"admin-ip-allowlist-2026-10-22"`

  - `"ce-claude-code-managed-settings-2026-10-06"`

  - `"ce-connectors-2026-09-16"`

  - `"ce-project-tags-2026-10-09"`

  - `"efs-2026-10-01"`

  - `"google-managed-data-controls-2026-09-01"`

  - `"mcp-client-2026-11-21"`

  - `"platform-efs-attestation-2026-11-05"`

  - `"resumption-2026-10-08"`

  - `"thinking-display-titles-2026-12-01"`

  - `"user-profiles-billing-2026-10-01"`

#### Body parameters

- `enabled_events: array of "external_key.failed" or "external_key.recovered" or "external_storage.failed" or 4 more`

  The event types to deliver to the endpoint. Must list at least one.

  - `"external_key.failed"`

  - `"external_key.recovered"`

  - `"external_storage.failed"`

  - `"external_storage.recovered"`

  - `"user_profile.enforcement_action_opened"`

  - `"user_profile.enforcement_action_resolved"`

  - `"user_profile.program_status_updated"`

- `url: string`

  The HTTPS URL that deliveries are sent to.

  minLength: 1

- `description: optional string`

  Notes about the endpoint.

- `name: optional string`

  A short label for the endpoint.

#### Returns

- `BetaNewOrganizationWebhookEndpoint object`

  A new organization webhook endpoint, with its signing secret.

  - `id: string`

    ID of the webhook endpoint.

  - `created_at: string`

    When the endpoint was created, in RFC 3339 format.

    format: date-time

  - `description: string`

    Notes about the endpoint. An empty string when none were given.

  - `disabled_reason: string`

    Why Anthropic disabled the endpoint automatically. An empty string when the endpoint is enabled, or when you disabled it.

  - `enabled_events: array of "external_key.failed" or "external_key.recovered" or "external_storage.failed" or 4 more`

    The event types delivered to the endpoint.

    - `"external_key.failed"`

    - `"external_key.recovered"`

    - `"external_storage.failed"`

    - `"external_storage.recovered"`

    - `"user_profile.enforcement_action_opened"`

    - `"user_profile.enforcement_action_resolved"`

    - `"user_profile.program_status_updated"`

  - `name: string`

    A short label for the endpoint. An empty string when none was given.

  - `signing_secret: string`

    The secret Anthropic signs deliveries to the endpoint with (prefix `whsec_`). No other response returns it, so store it now. To replace it, regenerate the signing secret.

  - `state: BetaOrganizationWebhookEndpointState`

    Whether deliveries are sent to the endpoint.

    - `"disabled"`

    - `"enabled"`

  - `updated_at: string`

    When the endpoint was last changed, in RFC 3339 format.

    format: date-time

  - `url: string`

    The HTTPS URL that deliveries are sent to.

#### Example

```bash
curl https://api.anthropic.com/v1/organizations/webhooks \
    -H 'Content-Type: application/json' \
    -H 'anthropic-version: 2026-10-21' \
    -H 'anthropic-beta: webhooks-2026-10-07' \
    -H "Authorization: Bearer $ANTHROPIC_API_KEY" \
    -d '{
          "enabled_events": [
            "user_profile.enforcement_action_opened",
            "user_profile.enforcement_action_resolved"
          ],
          "url": "https://example.com/anthropic-webhooks",
          "name": "Enforcement actions"
        }'
```

##### Response (200)

```json
{
  "id": "id",
  "created_at": "2019-12-27T18:11:19.117Z",
  "description": "description",
  "disabled_reason": "disabled_reason",
  "enabled_events": [
    "external_key.failed"
  ],
  "name": "name",
  "signing_secret": "signing_secret",
  "state": "disabled",
  "updated_at": "2019-12-27T18:11:19.117Z",
  "url": "url"
}
```

### List Organization Webhook Endpoints

**GET** `/v1/organizations/webhooks`

List the organization's webhook endpoints.

An organization webhook endpoint belongs to the organization rather than to one of its workspaces. The list does not include webhook endpoints that
belong to a workspace.

Every request must include the beta header `anthropic-beta: webhooks-2026-10-07`. A request without it returns `404`, exactly as if this API did not exist. Anthropic turns organization webhook endpoints on for each organization; until yours is on, requests also return `404`. Organization webhook endpoints are in beta and are not available to organizations with HIPAA readiness enabled.

#### Query parameters

- `after_id: optional string`

  ID of the object to use as a cursor for pagination. When provided, returns the page of results immediately after this object.

- `before_id: optional string`

  ID of a webhook endpoint to use as a cursor. Returns the first `limit` endpoints that come before it in list order, not the `limit` endpoints just before it.

- `limit: optional number`

  Number of items to return per page, up to `100`. The default, `0`, means `20`.

  default: 0, minimum: 0, maximum: 100

- `order: optional "asc" or "desc"`

  Sort order by `created_at`. Defaults to `desc`, newest first.

  - `"asc"`

  - `"desc"`

#### Headers

- `"anthropic-version": optional string`

  The version of the Claude API you want to use.

  Read more about versioning and our version history [here](https://platform.claude.com/docs/en/api/versioning?sdk=http).

- `"anthropic-beta": array of AnthropicBeta`

  This endpoint is in beta: requests must send `webhooks-2026-10-07` in this header.

  - `string`

  - `"computer-use-2024-10-22"`

  - `"computer-use-2025-01-24"`

  - `"output-128k-2025-02-19"`

  - `"mcp-client-2025-04-04"`

  - `"mcp-client-2025-11-20"`

  - `"dev-full-thinking-2025-05-14"`

  - `"interleaved-thinking-2025-05-14"`

  - `"code-execution-2025-05-22"`

  - `"context-1m-2025-08-07"`

  - `"context-management-2025-06-27"`

  - `"model-context-window-exceeded-2025-08-26"`

  - `"fast-mode-2026-02-01"`

  - `"output-300k-2026-03-24"`

  - `"user-profiles-2026-03-24"`

  - `"user-profiles-2026-08-18"`

  - `"user-profiles-2026-09-04"`

  - `"advisor-tool-2026-03-01"`

  - `"managed-agents-2026-04-01"`

  - `"dreaming-2026-04-21"`

  - `"thinking-token-count-2026-05-13"`

  - `"server-side-fallback-2026-06-01"`

  - `"server-side-fallback-2026-07-01"`

  - `"fallback-credit-2026-06-01"`

  - `"fallback-credit-2026-07-01"`

  - `"agent-memory-2026-07-22"`

  - `"mid-conversation-tool-changes-2026-07-01"`

  - `"compact-2026-01-12"`

  - `"computer-use-2025-11-24"`

  - `"mcp-tunnels-2026-06-22"`

  - `"structured-outputs-2025-11-13"`

  - `"task-budgets-2026-03-13"`

  - `"thinking-display-updates-2026-08-18"`

  - `"mid-conversation-output-config-2026-07-01"`

  - `"thinking-binding-controls-2026-08-01"`

  - `"mid-conversation-system-clear-at-2026-08-21"`

  - `"compact-2026-09-04"`

  - `"inline-tools-2026-09-15"`

  - `"mcp-client-2026-09-15"`

  - `"ce-plugins-2026-09-01"`

  - `"spend-limit-reads-2026-09-26"`

  - `"telemetry-destinations-2026-08-11"`

  - `"webhooks-2026-10-07"`

  - `"admin-user-sign-out-2026-10-08"`

  - `"message-threads-2026-08-12"`

  - `"analytics-usage-cost-2026-08-24"`

  - `"experimental-claude-tag-2026-10-21"`

  - `"admin-ip-allowlist-2026-10-22"`

  - `"ce-claude-code-managed-settings-2026-10-06"`

  - `"ce-connectors-2026-09-16"`

  - `"ce-project-tags-2026-10-09"`

  - `"efs-2026-10-01"`

  - `"google-managed-data-controls-2026-09-01"`

  - `"mcp-client-2026-11-21"`

  - `"platform-efs-attestation-2026-11-05"`

  - `"resumption-2026-10-08"`

  - `"thinking-display-titles-2026-12-01"`

  - `"user-profiles-billing-2026-10-01"`

#### Returns

- `data: array of BetaOrganizationWebhookEndpoint`

  The organization webhook endpoints on this page.

  - `id: string`

    ID of the webhook endpoint.

  - `created_at: string`

    When the endpoint was created, in RFC 3339 format.

    format: date-time

  - `description: string`

    Notes about the endpoint. An empty string when none were given.

  - `disabled_reason: string`

    Why Anthropic disabled the endpoint automatically. An empty string when the endpoint is enabled, or when you disabled it.

  - `enabled_events: array of "external_key.failed" or "external_key.recovered" or "external_storage.failed" or 4 more`

    The event types delivered to the endpoint.

    - `"external_key.failed"`

    - `"external_key.recovered"`

    - `"external_storage.failed"`

    - `"external_storage.recovered"`

    - `"user_profile.enforcement_action_opened"`

    - `"user_profile.enforcement_action_resolved"`

    - `"user_profile.program_status_updated"`

  - `name: string`

    A short label for the endpoint. An empty string when none was given.

  - `state: BetaOrganizationWebhookEndpointState`

    Whether deliveries are sent to the endpoint.

    - `"disabled"`

    - `"enabled"`

  - `updated_at: string`

    When the endpoint was last changed, in RFC 3339 format.

    format: date-time

  - `url: string`

    The HTTPS URL that deliveries are sent to.

- `has_more: boolean`

  Whether more endpoints follow this page in list order. With `before_id`, only endpoints before the cursor count.

- `first_id: optional string or null`

  First ID in the `data` list.

- `last_id: optional string or null`

  Last ID in the `data` list. Can be used as the `after_id` for the next page.

#### Example

```bash
curl https://api.anthropic.com/v1/organizations/webhooks \
    -H 'anthropic-version: 2026-10-21' \
    -H 'anthropic-beta: webhooks-2026-10-07' \
    -H "Authorization: Bearer $ANTHROPIC_API_KEY"
```

##### Response (200)

```json
{
  "data": [
    {
      "id": "id",
      "created_at": "2019-12-27T18:11:19.117Z",
      "description": "description",
      "disabled_reason": "disabled_reason",
      "enabled_events": [
        "external_key.failed"
      ],
      "name": "name",
      "state": "disabled",
      "updated_at": "2019-12-27T18:11:19.117Z",
      "url": "url"
    }
  ],
  "has_more": true,
  "first_id": "first_id",
  "last_id": "last_id"
}
```

### Get Organization Webhook Endpoint

**GET** `/v1/organizations/webhooks/{webhook_endpoint_id}`

Retrieve an organization webhook endpoint by ID.

Every request must include the beta header `anthropic-beta: webhooks-2026-10-07`. A request without it returns `404`, exactly as if this API did not exist. Anthropic turns organization webhook endpoints on for each organization; until yours is on, requests also return `404`. Organization webhook endpoints are in beta and are not available to organizations with HIPAA readiness enabled.

#### Path parameters

- `webhook_endpoint_id: string`

  ID of the webhook endpoint.

  maxLength: 2048

#### Headers

- `"anthropic-version": optional string`

  The version of the Claude API you want to use.

  Read more about versioning and our version history [here](https://platform.claude.com/docs/en/api/versioning?sdk=http).

- `"anthropic-beta": array of AnthropicBeta`

  This endpoint is in beta: requests must send `webhooks-2026-10-07` in this header.

  - `string`

  - `"computer-use-2024-10-22"`

  - `"computer-use-2025-01-24"`

  - `"output-128k-2025-02-19"`

  - `"mcp-client-2025-04-04"`

  - `"mcp-client-2025-11-20"`

  - `"dev-full-thinking-2025-05-14"`

  - `"interleaved-thinking-2025-05-14"`

  - `"code-execution-2025-05-22"`

  - `"context-1m-2025-08-07"`

  - `"context-management-2025-06-27"`

  - `"model-context-window-exceeded-2025-08-26"`

  - `"fast-mode-2026-02-01"`

  - `"output-300k-2026-03-24"`

  - `"user-profiles-2026-03-24"`

  - `"user-profiles-2026-08-18"`

  - `"user-profiles-2026-09-04"`

  - `"advisor-tool-2026-03-01"`

  - `"managed-agents-2026-04-01"`

  - `"dreaming-2026-04-21"`

  - `"thinking-token-count-2026-05-13"`

  - `"server-side-fallback-2026-06-01"`

  - `"server-side-fallback-2026-07-01"`

  - `"fallback-credit-2026-06-01"`

  - `"fallback-credit-2026-07-01"`

  - `"agent-memory-2026-07-22"`

  - `"mid-conversation-tool-changes-2026-07-01"`

  - `"compact-2026-01-12"`

  - `"computer-use-2025-11-24"`

  - `"mcp-tunnels-2026-06-22"`

  - `"structured-outputs-2025-11-13"`

  - `"task-budgets-2026-03-13"`

  - `"thinking-display-updates-2026-08-18"`

  - `"mid-conversation-output-config-2026-07-01"`

  - `"thinking-binding-controls-2026-08-01"`

  - `"mid-conversation-system-clear-at-2026-08-21"`

  - `"compact-2026-09-04"`

  - `"inline-tools-2026-09-15"`

  - `"mcp-client-2026-09-15"`

  - `"ce-plugins-2026-09-01"`

  - `"spend-limit-reads-2026-09-26"`

  - `"telemetry-destinations-2026-08-11"`

  - `"webhooks-2026-10-07"`

  - `"admin-user-sign-out-2026-10-08"`

  - `"message-threads-2026-08-12"`

  - `"analytics-usage-cost-2026-08-24"`

  - `"experimental-claude-tag-2026-10-21"`

  - `"admin-ip-allowlist-2026-10-22"`

  - `"ce-claude-code-managed-settings-2026-10-06"`

  - `"ce-connectors-2026-09-16"`

  - `"ce-project-tags-2026-10-09"`

  - `"efs-2026-10-01"`

  - `"google-managed-data-controls-2026-09-01"`

  - `"mcp-client-2026-11-21"`

  - `"platform-efs-attestation-2026-11-05"`

  - `"resumption-2026-10-08"`

  - `"thinking-display-titles-2026-12-01"`

  - `"user-profiles-billing-2026-10-01"`

#### Returns

- `BetaOrganizationWebhookEndpoint object`

  A webhook endpoint that belongs to the organization rather than to one of
  its workspaces.

  - `id: string`

    ID of the webhook endpoint.

  - `created_at: string`

    When the endpoint was created, in RFC 3339 format.

    format: date-time

  - `description: string`

    Notes about the endpoint. An empty string when none were given.

  - `disabled_reason: string`

    Why Anthropic disabled the endpoint automatically. An empty string when the endpoint is enabled, or when you disabled it.

  - `enabled_events: array of "external_key.failed" or "external_key.recovered" or "external_storage.failed" or 4 more`

    The event types delivered to the endpoint.

    - `"external_key.failed"`

    - `"external_key.recovered"`

    - `"external_storage.failed"`

    - `"external_storage.recovered"`

    - `"user_profile.enforcement_action_opened"`

    - `"user_profile.enforcement_action_resolved"`

    - `"user_profile.program_status_updated"`

  - `name: string`

    A short label for the endpoint. An empty string when none was given.

  - `state: BetaOrganizationWebhookEndpointState`

    Whether deliveries are sent to the endpoint.

    - `"disabled"`

    - `"enabled"`

  - `updated_at: string`

    When the endpoint was last changed, in RFC 3339 format.

    format: date-time

  - `url: string`

    The HTTPS URL that deliveries are sent to.

#### Example

```bash
curl https://api.anthropic.com/v1/organizations/webhooks/$WEBHOOK_ENDPOINT_ID \
    -H 'anthropic-version: 2026-10-21' \
    -H 'anthropic-beta: webhooks-2026-10-07' \
    -H "Authorization: Bearer $ANTHROPIC_API_KEY"
```

##### Response (200)

```json
{
  "id": "id",
  "created_at": "2019-12-27T18:11:19.117Z",
  "description": "description",
  "disabled_reason": "disabled_reason",
  "enabled_events": [
    "external_key.failed"
  ],
  "name": "name",
  "state": "disabled",
  "updated_at": "2019-12-27T18:11:19.117Z",
  "url": "url"
}
```

### Update Organization Webhook Endpoint

**POST** `/v1/organizations/webhooks/{webhook_endpoint_id}`

Update an organization webhook endpoint. Only the fields you send are changed.

Every request must include the beta header `anthropic-beta: webhooks-2026-10-07`. A request without it returns `404`, exactly as if this API did not exist. Anthropic turns organization webhook endpoints on for each organization; until yours is on, requests also return `404`. Organization webhook endpoints are in beta and are not available to organizations with HIPAA readiness enabled.

#### Path parameters

- `webhook_endpoint_id: string`

  ID of the webhook endpoint.

  maxLength: 2048

#### Headers

- `"anthropic-version": optional string`

  The version of the Claude API you want to use.

  Read more about versioning and our version history [here](https://platform.claude.com/docs/en/api/versioning?sdk=http).

- `"anthropic-beta": array of AnthropicBeta`

  This endpoint is in beta: requests must send `webhooks-2026-10-07` in this header.

  - `string`

  - `"computer-use-2024-10-22"`

  - `"computer-use-2025-01-24"`

  - `"output-128k-2025-02-19"`

  - `"mcp-client-2025-04-04"`

  - `"mcp-client-2025-11-20"`

  - `"dev-full-thinking-2025-05-14"`

  - `"interleaved-thinking-2025-05-14"`

  - `"code-execution-2025-05-22"`

  - `"context-1m-2025-08-07"`

  - `"context-management-2025-06-27"`

  - `"model-context-window-exceeded-2025-08-26"`

  - `"fast-mode-2026-02-01"`

  - `"output-300k-2026-03-24"`

  - `"user-profiles-2026-03-24"`

  - `"user-profiles-2026-08-18"`

  - `"user-profiles-2026-09-04"`

  - `"advisor-tool-2026-03-01"`

  - `"managed-agents-2026-04-01"`

  - `"dreaming-2026-04-21"`

  - `"thinking-token-count-2026-05-13"`

  - `"server-side-fallback-2026-06-01"`

  - `"server-side-fallback-2026-07-01"`

  - `"fallback-credit-2026-06-01"`

  - `"fallback-credit-2026-07-01"`

  - `"agent-memory-2026-07-22"`

  - `"mid-conversation-tool-changes-2026-07-01"`

  - `"compact-2026-01-12"`

  - `"computer-use-2025-11-24"`

  - `"mcp-tunnels-2026-06-22"`

  - `"structured-outputs-2025-11-13"`

  - `"task-budgets-2026-03-13"`

  - `"thinking-display-updates-2026-08-18"`

  - `"mid-conversation-output-config-2026-07-01"`

  - `"thinking-binding-controls-2026-08-01"`

  - `"mid-conversation-system-clear-at-2026-08-21"`

  - `"compact-2026-09-04"`

  - `"inline-tools-2026-09-15"`

  - `"mcp-client-2026-09-15"`

  - `"ce-plugins-2026-09-01"`

  - `"spend-limit-reads-2026-09-26"`

  - `"telemetry-destinations-2026-08-11"`

  - `"webhooks-2026-10-07"`

  - `"admin-user-sign-out-2026-10-08"`

  - `"message-threads-2026-08-12"`

  - `"analytics-usage-cost-2026-08-24"`

  - `"experimental-claude-tag-2026-10-21"`

  - `"admin-ip-allowlist-2026-10-22"`

  - `"ce-claude-code-managed-settings-2026-10-06"`

  - `"ce-connectors-2026-09-16"`

  - `"ce-project-tags-2026-10-09"`

  - `"efs-2026-10-01"`

  - `"google-managed-data-controls-2026-09-01"`

  - `"mcp-client-2026-11-21"`

  - `"platform-efs-attestation-2026-11-05"`

  - `"resumption-2026-10-08"`

  - `"thinking-display-titles-2026-12-01"`

  - `"user-profiles-billing-2026-10-01"`

#### Body parameters

- `description: optional string`

  Notes about the endpoint.

- `enabled_events: optional array of "external_key.failed" or "external_key.recovered" or "external_storage.failed" or 4 more`

  The event types to deliver to the endpoint. Replaces the whole set; an empty list leaves it unchanged.

  - `"external_key.failed"`

  - `"external_key.recovered"`

  - `"external_storage.failed"`

  - `"external_storage.recovered"`

  - `"user_profile.enforcement_action_opened"`

  - `"user_profile.enforcement_action_resolved"`

  - `"user_profile.program_status_updated"`

- `name: optional string`

  A short label for the endpoint.

- `state: optional "disabled" or "enabled"`

  `disabled` stops deliveries. `enabled` resumes them and clears `disabled_reason`. Events that happen while the endpoint is disabled are never delivered.

  - `"disabled"`

  - `"enabled"`

- `url: optional string`

  The HTTPS URL that deliveries are sent to.

  minLength: 1

#### Returns

- `BetaOrganizationWebhookEndpoint object`

  A webhook endpoint that belongs to the organization rather than to one of
  its workspaces.

  - `id: string`

    ID of the webhook endpoint.

  - `created_at: string`

    When the endpoint was created, in RFC 3339 format.

    format: date-time

  - `description: string`

    Notes about the endpoint. An empty string when none were given.

  - `disabled_reason: string`

    Why Anthropic disabled the endpoint automatically. An empty string when the endpoint is enabled, or when you disabled it.

  - `enabled_events: array of "external_key.failed" or "external_key.recovered" or "external_storage.failed" or 4 more`

    The event types delivered to the endpoint.

    - `"external_key.failed"`

    - `"external_key.recovered"`

    - `"external_storage.failed"`

    - `"external_storage.recovered"`

    - `"user_profile.enforcement_action_opened"`

    - `"user_profile.enforcement_action_resolved"`

    - `"user_profile.program_status_updated"`

  - `name: string`

    A short label for the endpoint. An empty string when none was given.

  - `state: BetaOrganizationWebhookEndpointState`

    Whether deliveries are sent to the endpoint.

    - `"disabled"`

    - `"enabled"`

  - `updated_at: string`

    When the endpoint was last changed, in RFC 3339 format.

    format: date-time

  - `url: string`

    The HTTPS URL that deliveries are sent to.

#### Example

```bash
curl https://api.anthropic.com/v1/organizations/webhooks/$WEBHOOK_ENDPOINT_ID \
    -H 'Content-Type: application/json' \
    -H 'anthropic-version: 2026-10-21' \
    -H 'anthropic-beta: webhooks-2026-10-07' \
    -H "Authorization: Bearer $ANTHROPIC_API_KEY" \
    -d '{}'
```

##### Response (200)

```json
{
  "id": "id",
  "created_at": "2019-12-27T18:11:19.117Z",
  "description": "description",
  "disabled_reason": "disabled_reason",
  "enabled_events": [
    "external_key.failed"
  ],
  "name": "name",
  "state": "disabled",
  "updated_at": "2019-12-27T18:11:19.117Z",
  "url": "url"
}
```

### Delete Organization Webhook Endpoint

**DELETE** `/v1/organizations/webhooks/{webhook_endpoint_id}`

Delete an organization webhook endpoint.

Every request must include the beta header `anthropic-beta: webhooks-2026-10-07`. A request without it returns `404`, exactly as if this API did not exist. Anthropic turns organization webhook endpoints on for each organization; until yours is on, requests also return `404`. Organization webhook endpoints are in beta and are not available to organizations with HIPAA readiness enabled.

#### Path parameters

- `webhook_endpoint_id: string`

  ID of the webhook endpoint.

  maxLength: 2048

#### Headers

- `"anthropic-version": optional string`

  The version of the Claude API you want to use.

  Read more about versioning and our version history [here](https://platform.claude.com/docs/en/api/versioning?sdk=http).

- `"anthropic-beta": array of AnthropicBeta`

  This endpoint is in beta: requests must send `webhooks-2026-10-07` in this header.

  - `string`

  - `"computer-use-2024-10-22"`

  - `"computer-use-2025-01-24"`

  - `"output-128k-2025-02-19"`

  - `"mcp-client-2025-04-04"`

  - `"mcp-client-2025-11-20"`

  - `"dev-full-thinking-2025-05-14"`

  - `"interleaved-thinking-2025-05-14"`

  - `"code-execution-2025-05-22"`

  - `"context-1m-2025-08-07"`

  - `"context-management-2025-06-27"`

  - `"model-context-window-exceeded-2025-08-26"`

  - `"fast-mode-2026-02-01"`

  - `"output-300k-2026-03-24"`

  - `"user-profiles-2026-03-24"`

  - `"user-profiles-2026-08-18"`

  - `"user-profiles-2026-09-04"`

  - `"advisor-tool-2026-03-01"`

  - `"managed-agents-2026-04-01"`

  - `"dreaming-2026-04-21"`

  - `"thinking-token-count-2026-05-13"`

  - `"server-side-fallback-2026-06-01"`

  - `"server-side-fallback-2026-07-01"`

  - `"fallback-credit-2026-06-01"`

  - `"fallback-credit-2026-07-01"`

  - `"agent-memory-2026-07-22"`

  - `"mid-conversation-tool-changes-2026-07-01"`

  - `"compact-2026-01-12"`

  - `"computer-use-2025-11-24"`

  - `"mcp-tunnels-2026-06-22"`

  - `"structured-outputs-2025-11-13"`

  - `"task-budgets-2026-03-13"`

  - `"thinking-display-updates-2026-08-18"`

  - `"mid-conversation-output-config-2026-07-01"`

  - `"thinking-binding-controls-2026-08-01"`

  - `"mid-conversation-system-clear-at-2026-08-21"`

  - `"compact-2026-09-04"`

  - `"inline-tools-2026-09-15"`

  - `"mcp-client-2026-09-15"`

  - `"ce-plugins-2026-09-01"`

  - `"spend-limit-reads-2026-09-26"`

  - `"telemetry-destinations-2026-08-11"`

  - `"webhooks-2026-10-07"`

  - `"admin-user-sign-out-2026-10-08"`

  - `"message-threads-2026-08-12"`

  - `"analytics-usage-cost-2026-08-24"`

  - `"experimental-claude-tag-2026-10-21"`

  - `"admin-ip-allowlist-2026-10-22"`

  - `"ce-claude-code-managed-settings-2026-10-06"`

  - `"ce-connectors-2026-09-16"`

  - `"ce-project-tags-2026-10-09"`

  - `"efs-2026-10-01"`

  - `"google-managed-data-controls-2026-09-01"`

  - `"mcp-client-2026-11-21"`

  - `"platform-efs-attestation-2026-11-05"`

  - `"resumption-2026-10-08"`

  - `"thinking-display-titles-2026-12-01"`

  - `"user-profiles-billing-2026-10-01"`

#### Returns

- `BetaDeletedOrganizationWebhookEndpoint object`

  A deleted organization webhook endpoint.

  - `type: "webhook_endpoint_deleted"`

    Always `webhook_endpoint_deleted`.

    default: webhook_endpoint_deleted

  - `webhook_endpoint_id: string`

    ID of the deleted webhook endpoint.

  - `id: string`

    **Deprecated**: Use `webhook_endpoint_id` instead; `id` always has the same value.

    ID of the deleted webhook endpoint.

#### Errors

Any method can also return the general [HTTP errors](https://platform.claude.com/docs/en/api/errors?sdk=http).

Each code below is the value of `error.details.error_code` in the response body.

- `sandbox_egress_restricted` (HTTP status 403)

  The request came from a Claude sandbox with restricted network access, which is not allowed to make this request. Send it from outside the sandbox, or from a sandbox with unrestricted network access.

#### Example

```bash
curl https://api.anthropic.com/v1/organizations/webhooks/$WEBHOOK_ENDPOINT_ID \
    -X DELETE \
    -H 'anthropic-version: 2026-10-21' \
    -H 'anthropic-beta: webhooks-2026-10-07' \
    -H "Authorization: Bearer $ANTHROPIC_API_KEY"
```

##### Response (200)

```json
{
  "id": "id",
  "type": "webhook_endpoint_deleted",
  "webhook_endpoint_id": "webhook_endpoint_id"
}
```

### Regenerate Organization Webhook Endpoint Signing Secret

**POST** `/v1/organizations/webhooks/{webhook_endpoint_id}/regenerate_signing_secret`

Replace an organization webhook endpoint's signing secret. The old secret stops
working immediately. The new secret is returned only in this response.

Every request must include the beta header `anthropic-beta: webhooks-2026-10-07`. A request without it returns `404`, exactly as if this API did not exist. Anthropic turns organization webhook endpoints on for each organization; until yours is on, requests also return `404`. Organization webhook endpoints are in beta and are not available to organizations with HIPAA readiness enabled.

#### Path parameters

- `webhook_endpoint_id: string`

  ID of the webhook endpoint.

  maxLength: 2048

#### Headers

- `"anthropic-version": optional string`

  The version of the Claude API you want to use.

  Read more about versioning and our version history [here](https://platform.claude.com/docs/en/api/versioning?sdk=http).

- `"anthropic-beta": array of AnthropicBeta`

  This endpoint is in beta: requests must send `webhooks-2026-10-07` in this header.

  - `string`

  - `"computer-use-2024-10-22"`

  - `"computer-use-2025-01-24"`

  - `"output-128k-2025-02-19"`

  - `"mcp-client-2025-04-04"`

  - `"mcp-client-2025-11-20"`

  - `"dev-full-thinking-2025-05-14"`

  - `"interleaved-thinking-2025-05-14"`

  - `"code-execution-2025-05-22"`

  - `"context-1m-2025-08-07"`

  - `"context-management-2025-06-27"`

  - `"model-context-window-exceeded-2025-08-26"`

  - `"fast-mode-2026-02-01"`

  - `"output-300k-2026-03-24"`

  - `"user-profiles-2026-03-24"`

  - `"user-profiles-2026-08-18"`

  - `"user-profiles-2026-09-04"`

  - `"advisor-tool-2026-03-01"`

  - `"managed-agents-2026-04-01"`

  - `"dreaming-2026-04-21"`

  - `"thinking-token-count-2026-05-13"`

  - `"server-side-fallback-2026-06-01"`

  - `"server-side-fallback-2026-07-01"`

  - `"fallback-credit-2026-06-01"`

  - `"fallback-credit-2026-07-01"`

  - `"agent-memory-2026-07-22"`

  - `"mid-conversation-tool-changes-2026-07-01"`

  - `"compact-2026-01-12"`

  - `"computer-use-2025-11-24"`

  - `"mcp-tunnels-2026-06-22"`

  - `"structured-outputs-2025-11-13"`

  - `"task-budgets-2026-03-13"`

  - `"thinking-display-updates-2026-08-18"`

  - `"mid-conversation-output-config-2026-07-01"`

  - `"thinking-binding-controls-2026-08-01"`

  - `"mid-conversation-system-clear-at-2026-08-21"`

  - `"compact-2026-09-04"`

  - `"inline-tools-2026-09-15"`

  - `"mcp-client-2026-09-15"`

  - `"ce-plugins-2026-09-01"`

  - `"spend-limit-reads-2026-09-26"`

  - `"telemetry-destinations-2026-08-11"`

  - `"webhooks-2026-10-07"`

  - `"admin-user-sign-out-2026-10-08"`

  - `"message-threads-2026-08-12"`

  - `"analytics-usage-cost-2026-08-24"`

  - `"experimental-claude-tag-2026-10-21"`

  - `"admin-ip-allowlist-2026-10-22"`

  - `"ce-claude-code-managed-settings-2026-10-06"`

  - `"ce-connectors-2026-09-16"`

  - `"ce-project-tags-2026-10-09"`

  - `"efs-2026-10-01"`

  - `"google-managed-data-controls-2026-09-01"`

  - `"mcp-client-2026-11-21"`

  - `"platform-efs-attestation-2026-11-05"`

  - `"resumption-2026-10-08"`

  - `"thinking-display-titles-2026-12-01"`

  - `"user-profiles-billing-2026-10-01"`

#### Returns

- `BetaOrganizationWebhookEndpointSigningSecret object`

  An organization webhook endpoint's new signing secret.

  - `signing_secret: string`

    The new signing secret. Deliveries are signed with it from now on, and no other response returns it.

#### Errors

Any method can also return the general [HTTP errors](https://platform.claude.com/docs/en/api/errors?sdk=http).

Each code below is the value of `error.details.error_code` in the response body.

- `sandbox_egress_restricted` (HTTP status 403)

  The request came from a Claude sandbox with restricted network access, which is not allowed to make this request. Send it from outside the sandbox, or from a sandbox with unrestricted network access.

#### Example

```bash
curl https://api.anthropic.com/v1/organizations/webhooks/$WEBHOOK_ENDPOINT_ID/regenerate_signing_secret \
    -X POST \
    -H 'Content-Length: 0' \
    -H 'anthropic-version: 2026-10-21' \
    -H 'anthropic-beta: webhooks-2026-10-07' \
    -H "Authorization: Bearer $ANTHROPIC_API_KEY"
```

##### Response (200)

```json
{
  "signing_secret": "signing_secret"
}
```

## Organization › Apps › Project Tag Keys

### List Project Tag Keys

**GET** `/v1/organizations/apps/project_tag_keys`

List the organization's tag keys, newest first.

**Accepted credentials:** an organization-level Admin API key with the `read:project_tags` scope.

Every request must include the beta header `anthropic-beta: ce-project-tags-2026-10-09`. The SDKs and the `ant` CLI send it for you. A request without it, or from an organization that doesn't have access to project tags, returns `404`. The Admin API for project tags is in beta for eligible Claude Enterprise organizations. See [Before you begin](https://platform.claude.com/docs/en/manage-claude/project-tags?sdk=http#before-you-begin).

#### Query parameters

- `include_archived: optional boolean`

  Whether to include archived tag keys. Defaults to `false`.

  default: false

- `limit: optional number`

  Number of items to return per page.

  Defaults to `20`. Ranges from `1` to `1000`.

  default: 20, minimum: 1, maximum: 1000

- `page: optional string`

  Cursor from the previous response's `next_page`. Send it with the same `include_archived` as that request. Otherwise, the request returns `400`.

  maxLength: 1024

#### Headers

- `"anthropic-version": optional string`

  The version of the Claude API you want to use.

  Read more about versioning and our version history [here](https://platform.claude.com/docs/en/api/versioning?sdk=http).

- `"anthropic-beta": array of AnthropicBeta`

  This endpoint is in beta: requests must send `ce-project-tags-2026-10-09` in this header.

  - `string`

  - `"computer-use-2024-10-22"`

  - `"computer-use-2025-01-24"`

  - `"output-128k-2025-02-19"`

  - `"mcp-client-2025-04-04"`

  - `"mcp-client-2025-11-20"`

  - `"dev-full-thinking-2025-05-14"`

  - `"interleaved-thinking-2025-05-14"`

  - `"code-execution-2025-05-22"`

  - `"context-1m-2025-08-07"`

  - `"context-management-2025-06-27"`

  - `"model-context-window-exceeded-2025-08-26"`

  - `"fast-mode-2026-02-01"`

  - `"output-300k-2026-03-24"`

  - `"user-profiles-2026-03-24"`

  - `"user-profiles-2026-08-18"`

  - `"user-profiles-2026-09-04"`

  - `"advisor-tool-2026-03-01"`

  - `"managed-agents-2026-04-01"`

  - `"dreaming-2026-04-21"`

  - `"thinking-token-count-2026-05-13"`

  - `"server-side-fallback-2026-06-01"`

  - `"server-side-fallback-2026-07-01"`

  - `"fallback-credit-2026-06-01"`

  - `"fallback-credit-2026-07-01"`

  - `"agent-memory-2026-07-22"`

  - `"mid-conversation-tool-changes-2026-07-01"`

  - `"compact-2026-01-12"`

  - `"computer-use-2025-11-24"`

  - `"mcp-tunnels-2026-06-22"`

  - `"structured-outputs-2025-11-13"`

  - `"task-budgets-2026-03-13"`

  - `"thinking-display-updates-2026-08-18"`

  - `"mid-conversation-output-config-2026-07-01"`

  - `"thinking-binding-controls-2026-08-01"`

  - `"mid-conversation-system-clear-at-2026-08-21"`

  - `"compact-2026-09-04"`

  - `"inline-tools-2026-09-15"`

  - `"mcp-client-2026-09-15"`

  - `"ce-plugins-2026-09-01"`

  - `"spend-limit-reads-2026-09-26"`

  - `"telemetry-destinations-2026-08-11"`

  - `"webhooks-2026-10-07"`

  - `"admin-user-sign-out-2026-10-08"`

  - `"message-threads-2026-08-12"`

  - `"analytics-usage-cost-2026-08-24"`

  - `"experimental-claude-tag-2026-10-21"`

  - `"admin-ip-allowlist-2026-10-22"`

  - `"ce-claude-code-managed-settings-2026-10-06"`

  - `"ce-connectors-2026-09-16"`

  - `"ce-project-tags-2026-10-09"`

  - `"efs-2026-10-01"`

  - `"google-managed-data-controls-2026-09-01"`

  - `"mcp-client-2026-11-21"`

  - `"platform-efs-attestation-2026-11-05"`

  - `"resumption-2026-10-08"`

  - `"thinking-display-titles-2026-12-01"`

  - `"user-profiles-billing-2026-10-01"`

#### Returns

- `data: array of BetaProjectTagKey`

  Tag keys on this page, newest first.

  - `type: "project_tag_key"`

    Object type. Always `project_tag_key`.

    default: project_tag_key

  - `id: string`

    ID of the tag key (prefixed `tkey_`).

  - `allow_any_value: boolean`

    Whether a project can be given a value that is not on the key's list. If `true`, it can be given any valid value except the key's archived listed values. If `false`, it can be given only the key's active listed values.

  - `allow_on_chats_and_sessions: boolean`

    Whether the tag key is also allowed on chats and sessions. Always `false` while the key is archived.

  - `archived_at: string or null`

    RFC 3339 datetime at which the tag key was archived, or `null` while it is active.

    format: date-time

  - `created_at: string`

    RFC 3339 datetime at which the tag key was created.

    format: date-time

  - `key: string`

    The key's name, as it appears in a project's `tags`.

- `next_page: string or null`

  Opaque cursor for the next page, or `null` if there are no more results. Pass it as `page`.

#### Errors

Any method can also return the general [HTTP errors](https://platform.claude.com/docs/en/api/errors?sdk=http).

Each code below is the value of `error.details.error_code` in the response body.

- `cmek_key_disabled` (HTTP status 400)

  The workspace's customer-managed encryption key is disabled or revoked. Re-enable the key, then retry.

- `sandbox_egress_restricted` (HTTP status 403)

  The request came from a Claude sandbox with restricted network access, which is not allowed to make this request. Send it from outside the sandbox, or from a sandbox with unrestricted network access.

#### Example

```bash
curl https://api.anthropic.com/v1/organizations/apps/project_tag_keys \
    -H 'anthropic-version: 2026-10-21' \
    -H 'anthropic-beta: ce-project-tags-2026-10-09' \
    -H "Authorization: Bearer $ANTHROPIC_API_KEY"
```

##### Response (200)

```json
{
  "data": [
    {
      "id": "id",
      "allow_any_value": true,
      "allow_on_chats_and_sessions": true,
      "archived_at": "2019-12-27T18:11:19.117Z",
      "created_at": "2019-12-27T18:11:19.117Z",
      "key": "key",
      "type": "project_tag_key"
    }
  ],
  "next_page": "next_page"
}
```

### Get Project Tag Key

**GET** `/v1/organizations/apps/project_tag_keys/{project_tag_key_id}`

Retrieve a tag key, archived or not.

**Accepted credentials:** an organization-level Admin API key with the `read:project_tags` scope.

Every request must include the beta header `anthropic-beta: ce-project-tags-2026-10-09`. The SDKs and the `ant` CLI send it for you. A request without it, or from an organization that doesn't have access to project tags, returns `404`. The Admin API for project tags is in beta for eligible Claude Enterprise organizations. See [Before you begin](https://platform.claude.com/docs/en/manage-claude/project-tags?sdk=http#before-you-begin).

#### Path parameters

- `project_tag_key_id: string`

  ID of the tag key (prefixed `tkey_`).

#### Headers

- `"anthropic-version": optional string`

  The version of the Claude API you want to use.

  Read more about versioning and our version history [here](https://platform.claude.com/docs/en/api/versioning?sdk=http).

- `"anthropic-beta": array of AnthropicBeta`

  This endpoint is in beta: requests must send `ce-project-tags-2026-10-09` in this header.

  - `string`

  - `"computer-use-2024-10-22"`

  - `"computer-use-2025-01-24"`

  - `"output-128k-2025-02-19"`

  - `"mcp-client-2025-04-04"`

  - `"mcp-client-2025-11-20"`

  - `"dev-full-thinking-2025-05-14"`

  - `"interleaved-thinking-2025-05-14"`

  - `"code-execution-2025-05-22"`

  - `"context-1m-2025-08-07"`

  - `"context-management-2025-06-27"`

  - `"model-context-window-exceeded-2025-08-26"`

  - `"fast-mode-2026-02-01"`

  - `"output-300k-2026-03-24"`

  - `"user-profiles-2026-03-24"`

  - `"user-profiles-2026-08-18"`

  - `"user-profiles-2026-09-04"`

  - `"advisor-tool-2026-03-01"`

  - `"managed-agents-2026-04-01"`

  - `"dreaming-2026-04-21"`

  - `"thinking-token-count-2026-05-13"`

  - `"server-side-fallback-2026-06-01"`

  - `"server-side-fallback-2026-07-01"`

  - `"fallback-credit-2026-06-01"`

  - `"fallback-credit-2026-07-01"`

  - `"agent-memory-2026-07-22"`

  - `"mid-conversation-tool-changes-2026-07-01"`

  - `"compact-2026-01-12"`

  - `"computer-use-2025-11-24"`

  - `"mcp-tunnels-2026-06-22"`

  - `"structured-outputs-2025-11-13"`

  - `"task-budgets-2026-03-13"`

  - `"thinking-display-updates-2026-08-18"`

  - `"mid-conversation-output-config-2026-07-01"`

  - `"thinking-binding-controls-2026-08-01"`

  - `"mid-conversation-system-clear-at-2026-08-21"`

  - `"compact-2026-09-04"`

  - `"inline-tools-2026-09-15"`

  - `"mcp-client-2026-09-15"`

  - `"ce-plugins-2026-09-01"`

  - `"spend-limit-reads-2026-09-26"`

  - `"telemetry-destinations-2026-08-11"`

  - `"webhooks-2026-10-07"`

  - `"admin-user-sign-out-2026-10-08"`

  - `"message-threads-2026-08-12"`

  - `"analytics-usage-cost-2026-08-24"`

  - `"experimental-claude-tag-2026-10-21"`

  - `"admin-ip-allowlist-2026-10-22"`

  - `"ce-claude-code-managed-settings-2026-10-06"`

  - `"ce-connectors-2026-09-16"`

  - `"ce-project-tags-2026-10-09"`

  - `"efs-2026-10-01"`

  - `"google-managed-data-controls-2026-09-01"`

  - `"mcp-client-2026-11-21"`

  - `"platform-efs-attestation-2026-11-05"`

  - `"resumption-2026-10-08"`

  - `"thinking-display-titles-2026-12-01"`

  - `"user-profiles-billing-2026-10-01"`

#### Returns

- `BetaProjectTagKey object`

  One tag key the organization defined in claude.ai.

  - `type: "project_tag_key"`

    Object type. Always `project_tag_key`.

    default: project_tag_key

  - `id: string`

    ID of the tag key (prefixed `tkey_`).

  - `allow_any_value: boolean`

    Whether a project can be given a value that is not on the key's list. If `true`, it can be given any valid value except the key's archived listed values. If `false`, it can be given only the key's active listed values.

  - `allow_on_chats_and_sessions: boolean`

    Whether the tag key is also allowed on chats and sessions. Always `false` while the key is archived.

  - `archived_at: string or null`

    RFC 3339 datetime at which the tag key was archived, or `null` while it is active.

    format: date-time

  - `created_at: string`

    RFC 3339 datetime at which the tag key was created.

    format: date-time

  - `key: string`

    The key's name, as it appears in a project's `tags`.

#### Errors

Any method can also return the general [HTTP errors](https://platform.claude.com/docs/en/api/errors?sdk=http).

Each code below is the value of `error.details.error_code` in the response body.

- `cmek_key_disabled` (HTTP status 400)

  The workspace's customer-managed encryption key is disabled or revoked. Re-enable the key, then retry.

- `sandbox_egress_restricted` (HTTP status 403)

  The request came from a Claude sandbox with restricted network access, which is not allowed to make this request. Send it from outside the sandbox, or from a sandbox with unrestricted network access.

#### Example

```bash
curl https://api.anthropic.com/v1/organizations/apps/project_tag_keys/$PROJECT_TAG_KEY_ID \
    -H 'anthropic-version: 2026-10-21' \
    -H 'anthropic-beta: ce-project-tags-2026-10-09' \
    -H "Authorization: Bearer $ANTHROPIC_API_KEY"
```

##### Response (200)

```json
{
  "id": "id",
  "allow_any_value": true,
  "allow_on_chats_and_sessions": true,
  "archived_at": "2019-12-27T18:11:19.117Z",
  "created_at": "2019-12-27T18:11:19.117Z",
  "key": "key",
  "type": "project_tag_key"
}
```

## Organization › Apps › Project Tag Keys › Values

### List Project Tag Values

**GET** `/v1/organizations/apps/project_tag_keys/{project_tag_key_id}/values`

List the values on a tag key's list, ordered by their lower-case form.

If the key's `allow_any_value` is `true`, the request returns a `400` with error code `tag_key_not_list`, even if the key still has a list from before it was switched to allow any value.

**Accepted credentials:** an organization-level Admin API key with the `read:project_tags` scope.

Every request must include the beta header `anthropic-beta: ce-project-tags-2026-10-09`. The SDKs and the `ant` CLI send it for you. A request without it, or from an organization that doesn't have access to project tags, returns `404`. The Admin API for project tags is in beta for eligible Claude Enterprise organizations. See [Before you begin](https://platform.claude.com/docs/en/manage-claude/project-tags?sdk=http#before-you-begin).

#### Path parameters

- `project_tag_key_id: string`

  ID of the tag key (prefixed `tkey_`).

#### Query parameters

- `include_archived: optional boolean`

  Whether to include archived values. Defaults to `false`.

  default: false

- `limit: optional number`

  Number of items to return per page.

  Defaults to `20`. Ranges from `1` to `100`.

  default: 20, minimum: 1, maximum: 100

- `page: optional string`

  Cursor from the previous response's `next_page`. Send it with the same `include_archived` and `prefix` as that request. Otherwise, the request returns `400`.

  maxLength: 48000

- `prefix: optional string`

  Only return values that begin with this text, ignoring letter case. Must be 1 to 256 characters.

  minLength: 1, maxLength: 256

#### Headers

- `"anthropic-version": optional string`

  The version of the Claude API you want to use.

  Read more about versioning and our version history [here](https://platform.claude.com/docs/en/api/versioning?sdk=http).

- `"anthropic-beta": array of AnthropicBeta`

  This endpoint is in beta: requests must send `ce-project-tags-2026-10-09` in this header.

  - `string`

  - `"computer-use-2024-10-22"`

  - `"computer-use-2025-01-24"`

  - `"output-128k-2025-02-19"`

  - `"mcp-client-2025-04-04"`

  - `"mcp-client-2025-11-20"`

  - `"dev-full-thinking-2025-05-14"`

  - `"interleaved-thinking-2025-05-14"`

  - `"code-execution-2025-05-22"`

  - `"context-1m-2025-08-07"`

  - `"context-management-2025-06-27"`

  - `"model-context-window-exceeded-2025-08-26"`

  - `"fast-mode-2026-02-01"`

  - `"output-300k-2026-03-24"`

  - `"user-profiles-2026-03-24"`

  - `"user-profiles-2026-08-18"`

  - `"user-profiles-2026-09-04"`

  - `"advisor-tool-2026-03-01"`

  - `"managed-agents-2026-04-01"`

  - `"dreaming-2026-04-21"`

  - `"thinking-token-count-2026-05-13"`

  - `"server-side-fallback-2026-06-01"`

  - `"server-side-fallback-2026-07-01"`

  - `"fallback-credit-2026-06-01"`

  - `"fallback-credit-2026-07-01"`

  - `"agent-memory-2026-07-22"`

  - `"mid-conversation-tool-changes-2026-07-01"`

  - `"compact-2026-01-12"`

  - `"computer-use-2025-11-24"`

  - `"mcp-tunnels-2026-06-22"`

  - `"structured-outputs-2025-11-13"`

  - `"task-budgets-2026-03-13"`

  - `"thinking-display-updates-2026-08-18"`

  - `"mid-conversation-output-config-2026-07-01"`

  - `"thinking-binding-controls-2026-08-01"`

  - `"mid-conversation-system-clear-at-2026-08-21"`

  - `"compact-2026-09-04"`

  - `"inline-tools-2026-09-15"`

  - `"mcp-client-2026-09-15"`

  - `"ce-plugins-2026-09-01"`

  - `"spend-limit-reads-2026-09-26"`

  - `"telemetry-destinations-2026-08-11"`

  - `"webhooks-2026-10-07"`

  - `"admin-user-sign-out-2026-10-08"`

  - `"message-threads-2026-08-12"`

  - `"analytics-usage-cost-2026-08-24"`

  - `"experimental-claude-tag-2026-10-21"`

  - `"admin-ip-allowlist-2026-10-22"`

  - `"ce-claude-code-managed-settings-2026-10-06"`

  - `"ce-connectors-2026-09-16"`

  - `"ce-project-tags-2026-10-09"`

  - `"efs-2026-10-01"`

  - `"google-managed-data-controls-2026-09-01"`

  - `"mcp-client-2026-11-21"`

  - `"platform-efs-attestation-2026-11-05"`

  - `"resumption-2026-10-08"`

  - `"thinking-display-titles-2026-12-01"`

  - `"user-profiles-billing-2026-10-01"`

#### Returns

- `data: array of BetaProjectTagValue`

  Listed values on this page, ordered by their lower-case form.

  - `type: "project_tag_value"`

    Object type. Always `project_tag_value`.

    default: project_tag_value

  - `archived_at: string or null`

    RFC 3339 datetime at which the value was archived, or `null` while it is active.

    format: date-time

  - `created_at: string`

    RFC 3339 datetime at which the tag key first had this value, whether it was added to the list or set on a project.

    format: date-time

  - `project_tag_key_id: string`

    ID of the tag key the value belongs to (prefixed `tkey_`).

  - `value: string`

    The value's text. Unique within its tag key and matched exactly, including letter case.

- `next_page: string or null`

  Opaque cursor for the next page, or `null` if there are no more results. Pass it as `page`.

#### Errors

Any method can also return the general [HTTP errors](https://platform.claude.com/docs/en/api/errors?sdk=http).

Each code below is the value of `error.details.error_code` in the response body.

- `cmek_key_disabled` (HTTP status 400)

  The workspace's customer-managed encryption key is disabled or revoked. Re-enable the key, then retry.

- `tag_key_not_list` (HTTP status 400)

  The tag key accepts any value, so this API does not list its values or add values to it. An owner can switch it to a list in claude.ai's settings.

- `sandbox_egress_restricted` (HTTP status 403)

  The request came from a Claude sandbox with restricted network access, which is not allowed to make this request. Send it from outside the sandbox, or from a sandbox with unrestricted network access.

#### Example

```bash
curl https://api.anthropic.com/v1/organizations/apps/project_tag_keys/$PROJECT_TAG_KEY_ID/values \
    -H 'anthropic-version: 2026-10-21' \
    -H 'anthropic-beta: ce-project-tags-2026-10-09' \
    -H "Authorization: Bearer $ANTHROPIC_API_KEY"
```

##### Response (200)

```json
{
  "data": [
    {
      "archived_at": "2019-12-27T18:11:19.117Z",
      "created_at": "2019-12-27T18:11:19.117Z",
      "project_tag_key_id": "project_tag_key_id",
      "type": "project_tag_value",
      "value": "value"
    }
  ],
  "next_page": "next_page"
}
```

### Add Project Tag Value

**POST** `/v1/organizations/apps/project_tag_keys/{project_tag_key_id}/values`

Add a value to a tag key's list. A value that's already on the list is returned unchanged. If it's archived, it stays archived, so check `archived_at` in the response.

If the key's `allow_any_value` is `true`, the request returns a `400` with error code `tag_key_not_list`. If the key is archived, it returns a `400` with error code `tag_key_archived`.

**Accepted credentials:** an organization-level Admin API key with the `write:project_tags` scope.

Every request must include the beta header `anthropic-beta: ce-project-tags-2026-10-09`. The SDKs and the `ant` CLI send it for you. A request without it, or from an organization that doesn't have access to project tags, returns `404`. The Admin API for project tags is in beta for eligible Claude Enterprise organizations. See [Before you begin](https://platform.claude.com/docs/en/manage-claude/project-tags?sdk=http#before-you-begin).

A write that returns `503` may have applied. Retrying it is safe.

#### Path parameters

- `project_tag_key_id: string`

  ID of the tag key (prefixed `tkey_`).

#### Headers

- `"anthropic-version": optional string`

  The version of the Claude API you want to use.

  Read more about versioning and our version history [here](https://platform.claude.com/docs/en/api/versioning?sdk=http).

- `"anthropic-beta": array of AnthropicBeta`

  This endpoint is in beta: requests must send `ce-project-tags-2026-10-09` in this header.

  - `string`

  - `"computer-use-2024-10-22"`

  - `"computer-use-2025-01-24"`

  - `"output-128k-2025-02-19"`

  - `"mcp-client-2025-04-04"`

  - `"mcp-client-2025-11-20"`

  - `"dev-full-thinking-2025-05-14"`

  - `"interleaved-thinking-2025-05-14"`

  - `"code-execution-2025-05-22"`

  - `"context-1m-2025-08-07"`

  - `"context-management-2025-06-27"`

  - `"model-context-window-exceeded-2025-08-26"`

  - `"fast-mode-2026-02-01"`

  - `"output-300k-2026-03-24"`

  - `"user-profiles-2026-03-24"`

  - `"user-profiles-2026-08-18"`

  - `"user-profiles-2026-09-04"`

  - `"advisor-tool-2026-03-01"`

  - `"managed-agents-2026-04-01"`

  - `"dreaming-2026-04-21"`

  - `"thinking-token-count-2026-05-13"`

  - `"server-side-fallback-2026-06-01"`

  - `"server-side-fallback-2026-07-01"`

  - `"fallback-credit-2026-06-01"`

  - `"fallback-credit-2026-07-01"`

  - `"agent-memory-2026-07-22"`

  - `"mid-conversation-tool-changes-2026-07-01"`

  - `"compact-2026-01-12"`

  - `"computer-use-2025-11-24"`

  - `"mcp-tunnels-2026-06-22"`

  - `"structured-outputs-2025-11-13"`

  - `"task-budgets-2026-03-13"`

  - `"thinking-display-updates-2026-08-18"`

  - `"mid-conversation-output-config-2026-07-01"`

  - `"thinking-binding-controls-2026-08-01"`

  - `"mid-conversation-system-clear-at-2026-08-21"`

  - `"compact-2026-09-04"`

  - `"inline-tools-2026-09-15"`

  - `"mcp-client-2026-09-15"`

  - `"ce-plugins-2026-09-01"`

  - `"spend-limit-reads-2026-09-26"`

  - `"telemetry-destinations-2026-08-11"`

  - `"webhooks-2026-10-07"`

  - `"admin-user-sign-out-2026-10-08"`

  - `"message-threads-2026-08-12"`

  - `"analytics-usage-cost-2026-08-24"`

  - `"experimental-claude-tag-2026-10-21"`

  - `"admin-ip-allowlist-2026-10-22"`

  - `"ce-claude-code-managed-settings-2026-10-06"`

  - `"ce-connectors-2026-09-16"`

  - `"ce-project-tags-2026-10-09"`

  - `"efs-2026-10-01"`

  - `"google-managed-data-controls-2026-09-01"`

  - `"mcp-client-2026-11-21"`

  - `"platform-efs-attestation-2026-11-05"`

  - `"resumption-2026-10-08"`

  - `"thinking-display-titles-2026-12-01"`

  - `"user-profiles-billing-2026-10-01"`

#### Body parameters

- `value: string`

  The value to add, 1 to 256 characters. A value that's already on the list, compared exactly and case-sensitively, is returned unchanged. If it's archived, it stays archived, so check `archived_at` in the response.

  minLength: 1, maxLength: 256

#### Returns

- `BetaProjectTagValue object`

  One of a tag key's listed values.

  - `type: "project_tag_value"`

    Object type. Always `project_tag_value`.

    default: project_tag_value

  - `archived_at: string or null`

    RFC 3339 datetime at which the value was archived, or `null` while it is active.

    format: date-time

  - `created_at: string`

    RFC 3339 datetime at which the tag key first had this value, whether it was added to the list or set on a project.

    format: date-time

  - `project_tag_key_id: string`

    ID of the tag key the value belongs to (prefixed `tkey_`).

  - `value: string`

    The value's text. Unique within its tag key and matched exactly, including letter case.

#### Errors

Any method can also return the general [HTTP errors](https://platform.claude.com/docs/en/api/errors?sdk=http).

Each code below is the value of `error.details.error_code` in the response body.

- `cmek_key_disabled` (HTTP status 400)

  The workspace's customer-managed encryption key is disabled or revoked. Re-enable the key, then retry.

- `invalid_tag_value` (HTTP status 400)

  A tag value is not a string of 1 to 256 characters with no leading or trailing whitespace, no `anthropic:` prefix in any letter case, and no control, line-break, invisible or blank-looking characters. A project's tags also take `null`, which removes a key's value.

- `tag_key_archived` (HTTP status 400)

  The tag key is archived. Values cannot be added to it, and a project's value for it can only be removed or sent back unchanged.

- `tag_key_not_list` (HTTP status 400)

  The tag key accepts any value, so this API does not list its values or add values to it. An owner can switch it to a list in claude.ai's settings.

- `too_many_listed_tag_values` (HTTP status 400)

  The tag key already has the maximum number of active values on its list. Archive values in claude.ai's settings first.

- `sandbox_egress_restricted` (HTTP status 403)

  The request came from a Claude sandbox with restricted network access, which is not allowed to make this request. Send it from outside the sandbox, or from a sandbox with unrestricted network access.

#### Example

```bash
curl https://api.anthropic.com/v1/organizations/apps/project_tag_keys/$PROJECT_TAG_KEY_ID/values \
    -H 'Content-Type: application/json' \
    -H 'anthropic-version: 2026-10-21' \
    -H 'anthropic-beta: ce-project-tags-2026-10-09' \
    -H "Authorization: Bearer $ANTHROPIC_API_KEY" \
    -d '{
          "value": "x"
        }'
```

##### Response (200)

```json
{
  "archived_at": "2019-12-27T18:11:19.117Z",
  "created_at": "2019-12-27T18:11:19.117Z",
  "project_tag_key_id": "project_tag_key_id",
  "type": "project_tag_value",
  "value": "value"
}
```

## Organization › Apps › Projects › Tags

### Get Project Tags

**GET** `/v1/organizations/apps/projects/{claude_project_id}/tags`

Retrieve a project's tags.

Not every project can have tags. See [Which projects can have tags](https://platform.claude.com/docs/en/manage-claude/project-tags?sdk=http#which-projects-can-have-tags).

**Accepted credentials:** an organization-level Admin API key with the `read:project_tags` scope.

Every request must include the beta header `anthropic-beta: ce-project-tags-2026-10-09`. The SDKs and the `ant` CLI send it for you. A request without it, or from an organization that doesn't have access to project tags, returns `404`. The Admin API for project tags is in beta for eligible Claude Enterprise organizations. See [Before you begin](https://platform.claude.com/docs/en/manage-claude/project-tags?sdk=http#before-you-begin).

#### Path parameters

- `claude_project_id: string`

  ID of the project. Treat it as an opaque string. These endpoints don't list projects. To get the ID, see [Find a project's ID](https://platform.claude.com/docs/en/manage-claude/project-tags?sdk=http#find-a-projects-id).

#### Headers

- `"anthropic-version": optional string`

  The version of the Claude API you want to use.

  Read more about versioning and our version history [here](https://platform.claude.com/docs/en/api/versioning?sdk=http).

- `"anthropic-beta": array of AnthropicBeta`

  This endpoint is in beta: requests must send `ce-project-tags-2026-10-09` in this header.

  - `string`

  - `"computer-use-2024-10-22"`

  - `"computer-use-2025-01-24"`

  - `"output-128k-2025-02-19"`

  - `"mcp-client-2025-04-04"`

  - `"mcp-client-2025-11-20"`

  - `"dev-full-thinking-2025-05-14"`

  - `"interleaved-thinking-2025-05-14"`

  - `"code-execution-2025-05-22"`

  - `"context-1m-2025-08-07"`

  - `"context-management-2025-06-27"`

  - `"model-context-window-exceeded-2025-08-26"`

  - `"fast-mode-2026-02-01"`

  - `"output-300k-2026-03-24"`

  - `"user-profiles-2026-03-24"`

  - `"user-profiles-2026-08-18"`

  - `"user-profiles-2026-09-04"`

  - `"advisor-tool-2026-03-01"`

  - `"managed-agents-2026-04-01"`

  - `"dreaming-2026-04-21"`

  - `"thinking-token-count-2026-05-13"`

  - `"server-side-fallback-2026-06-01"`

  - `"server-side-fallback-2026-07-01"`

  - `"fallback-credit-2026-06-01"`

  - `"fallback-credit-2026-07-01"`

  - `"agent-memory-2026-07-22"`

  - `"mid-conversation-tool-changes-2026-07-01"`

  - `"compact-2026-01-12"`

  - `"computer-use-2025-11-24"`

  - `"mcp-tunnels-2026-06-22"`

  - `"structured-outputs-2025-11-13"`

  - `"task-budgets-2026-03-13"`

  - `"thinking-display-updates-2026-08-18"`

  - `"mid-conversation-output-config-2026-07-01"`

  - `"thinking-binding-controls-2026-08-01"`

  - `"mid-conversation-system-clear-at-2026-08-21"`

  - `"compact-2026-09-04"`

  - `"inline-tools-2026-09-15"`

  - `"mcp-client-2026-09-15"`

  - `"ce-plugins-2026-09-01"`

  - `"spend-limit-reads-2026-09-26"`

  - `"telemetry-destinations-2026-08-11"`

  - `"webhooks-2026-10-07"`

  - `"admin-user-sign-out-2026-10-08"`

  - `"message-threads-2026-08-12"`

  - `"analytics-usage-cost-2026-08-24"`

  - `"experimental-claude-tag-2026-10-21"`

  - `"admin-ip-allowlist-2026-10-22"`

  - `"ce-claude-code-managed-settings-2026-10-06"`

  - `"ce-connectors-2026-09-16"`

  - `"ce-project-tags-2026-10-09"`

  - `"efs-2026-10-01"`

  - `"google-managed-data-controls-2026-09-01"`

  - `"mcp-client-2026-11-21"`

  - `"platform-efs-attestation-2026-11-05"`

  - `"resumption-2026-10-08"`

  - `"thinking-display-titles-2026-12-01"`

  - `"user-profiles-billing-2026-10-01"`

#### Returns

- `BetaProjectTags object`

  A project's tags.

  - `type: "project_tags"`

    Object type. Always `project_tags`.

    default: project_tags

  - `claude_project_id: string`

    The project's ID. Treat it as an opaque string.

  - `tags: map[string]`

    The project's tags. Each name is a tag key's `key`, and each value is the project's value for that key. Archived keys are included. A key with no value is absent, and the object is empty when the project has no tags.

#### Errors

Any method can also return the general [HTTP errors](https://platform.claude.com/docs/en/api/errors?sdk=http).

Each code below is the value of `error.details.error_code` in the response body.

- `cmek_key_disabled` (HTTP status 400)

  The workspace's customer-managed encryption key is disabled or revoked. Re-enable the key, then retry.

- `sandbox_egress_restricted` (HTTP status 403)

  The request came from a Claude sandbox with restricted network access, which is not allowed to make this request. Send it from outside the sandbox, or from a sandbox with unrestricted network access.

#### Example

```bash
curl https://api.anthropic.com/v1/organizations/apps/projects/$CLAUDE_PROJECT_ID/tags \
    -H 'anthropic-version: 2026-10-21' \
    -H 'anthropic-beta: ce-project-tags-2026-10-09' \
    -H "Authorization: Bearer $ANTHROPIC_API_KEY"
```

##### Response (200)

```json
{
  "claude_project_id": "claude_project_id",
  "tags": {
    "foo": "string"
  },
  "type": "project_tags"
}
```

### Update Project Tags

**POST** `/v1/organizations/apps/projects/{claude_project_id}/tags`

Set or remove a project's tags, merging the changes into the tags it has. Values for keys you don't name are kept.

Not every project can have tags. See [Which projects can have tags](https://platform.claude.com/docs/en/manage-claude/project-tags?sdk=http#which-projects-can-have-tags).

A tag set with an upgraded project's classic ID stays on the classic project and doesn't reach the upgraded project.

On the project that the request names, all of the changes apply, or none do. A project can have values for at most 16 tag keys, archived keys included. The limit applies to the result, so one request can remove a tag and add another.

**Accepted credentials:** an organization-level Admin API key with the `write:project_tags` scope.

Every request must include the beta header `anthropic-beta: ce-project-tags-2026-10-09`. The SDKs and the `ant` CLI send it for you. A request without it, or from an organization that doesn't have access to project tags, returns `404`. The Admin API for project tags is in beta for eligible Claude Enterprise organizations. See [Before you begin](https://platform.claude.com/docs/en/manage-claude/project-tags?sdk=http#before-you-begin).

A write that returns `503` may have applied. Retrying it is safe.

#### Path parameters

- `claude_project_id: string`

  ID of the project. Treat it as an opaque string. These endpoints don't list projects. To get the ID, see [Find a project's ID](https://platform.claude.com/docs/en/manage-claude/project-tags?sdk=http#find-a-projects-id).

#### Headers

- `"anthropic-version": optional string`

  The version of the Claude API you want to use.

  Read more about versioning and our version history [here](https://platform.claude.com/docs/en/api/versioning?sdk=http).

- `"anthropic-beta": array of AnthropicBeta`

  This endpoint is in beta: requests must send `ce-project-tags-2026-10-09` in this header.

  - `string`

  - `"computer-use-2024-10-22"`

  - `"computer-use-2025-01-24"`

  - `"output-128k-2025-02-19"`

  - `"mcp-client-2025-04-04"`

  - `"mcp-client-2025-11-20"`

  - `"dev-full-thinking-2025-05-14"`

  - `"interleaved-thinking-2025-05-14"`

  - `"code-execution-2025-05-22"`

  - `"context-1m-2025-08-07"`

  - `"context-management-2025-06-27"`

  - `"model-context-window-exceeded-2025-08-26"`

  - `"fast-mode-2026-02-01"`

  - `"output-300k-2026-03-24"`

  - `"user-profiles-2026-03-24"`

  - `"user-profiles-2026-08-18"`

  - `"user-profiles-2026-09-04"`

  - `"advisor-tool-2026-03-01"`

  - `"managed-agents-2026-04-01"`

  - `"dreaming-2026-04-21"`

  - `"thinking-token-count-2026-05-13"`

  - `"server-side-fallback-2026-06-01"`

  - `"server-side-fallback-2026-07-01"`

  - `"fallback-credit-2026-06-01"`

  - `"fallback-credit-2026-07-01"`

  - `"agent-memory-2026-07-22"`

  - `"mid-conversation-tool-changes-2026-07-01"`

  - `"compact-2026-01-12"`

  - `"computer-use-2025-11-24"`

  - `"mcp-tunnels-2026-06-22"`

  - `"structured-outputs-2025-11-13"`

  - `"task-budgets-2026-03-13"`

  - `"thinking-display-updates-2026-08-18"`

  - `"mid-conversation-output-config-2026-07-01"`

  - `"thinking-binding-controls-2026-08-01"`

  - `"mid-conversation-system-clear-at-2026-08-21"`

  - `"compact-2026-09-04"`

  - `"inline-tools-2026-09-15"`

  - `"mcp-client-2026-09-15"`

  - `"ce-plugins-2026-09-01"`

  - `"spend-limit-reads-2026-09-26"`

  - `"telemetry-destinations-2026-08-11"`

  - `"webhooks-2026-10-07"`

  - `"admin-user-sign-out-2026-10-08"`

  - `"message-threads-2026-08-12"`

  - `"analytics-usage-cost-2026-08-24"`

  - `"experimental-claude-tag-2026-10-21"`

  - `"admin-ip-allowlist-2026-10-22"`

  - `"ce-claude-code-managed-settings-2026-10-06"`

  - `"ce-connectors-2026-09-16"`

  - `"ce-project-tags-2026-10-09"`

  - `"efs-2026-10-01"`

  - `"google-managed-data-controls-2026-09-01"`

  - `"mcp-client-2026-11-21"`

  - `"platform-efs-attestation-2026-11-05"`

  - `"resumption-2026-10-08"`

  - `"thinking-display-titles-2026-12-01"`

  - `"user-profiles-billing-2026-10-01"`

#### Body parameters

- `tags: map[string]`

  Changes to merge into the project's tags, at most 64 tag keys. Each name must match a tag key's `key` exactly, including letter case. A string of 1 to 256 characters sets or replaces the tag key's value, and `null` removes it. Tag keys that you don't name keep their values, and `{}` changes nothing.

#### Returns

- `BetaProjectTags object`

  A project's tags.

  - `type: "project_tags"`

    Object type. Always `project_tags`.

    default: project_tags

  - `claude_project_id: string`

    The project's ID. Treat it as an opaque string.

  - `tags: map[string]`

    The project's tags. Each name is a tag key's `key`, and each value is the project's value for that key. Archived keys are included. A key with no value is absent, and the object is empty when the project has no tags.

#### Errors

Any method can also return the general [HTTP errors](https://platform.claude.com/docs/en/api/errors?sdk=http).

Each code below is the value of `error.details.error_code` in the response body.

- `cmek_key_disabled` (HTTP status 400)

  The workspace's customer-managed encryption key is disabled or revoked. Re-enable the key, then retry.

- `invalid_tag_value` (HTTP status 400)

  A tag value is not a string of 1 to 256 characters with no leading or trailing whitespace, no `anthropic:` prefix in any letter case, and no control, line-break, invisible or blank-looking characters. A project's tags also take `null`, which removes a key's value.

- `tag_key_archived` (HTTP status 400)

  The tag key is archived. Values cannot be added to it, and a project's value for it can only be removed or sent back unchanged.

- `tag_value_archived` (HTTP status 400)

  The tag key accepts any value except the archived values on its list, and this is one of them, so only a project that already has it can keep it. Use another value.

- `tag_value_not_on_list` (HTTP status 400)

  The tag key accepts only its active listed values, or the value the project already has. Add the value to the list first; an archived value must be made active again in claude.ai's settings.

- `too_many_unlisted_tag_values` (HTTP status 400)

  The tag key accepts any value and has reached its limit of different values that are not on its list. Use a value it has had before, use another tag key, or have an owner switch it to a list in claude.ai's settings and add the value to the list.

- `unknown_tag_key` (HTTP status 400)

  A key in `tags` does not exactly match the name of one of the organization's tag keys (case-sensitive).

- `sandbox_egress_restricted` (HTTP status 403)

  The request came from a Claude sandbox with restricted network access, which is not allowed to make this request. Send it from outside the sandbox, or from a sandbox with unrestricted network access.

#### Example

```bash
curl https://api.anthropic.com/v1/organizations/apps/projects/$CLAUDE_PROJECT_ID/tags \
    -H 'Content-Type: application/json' \
    -H 'anthropic-version: 2026-10-21' \
    -H 'anthropic-beta: ce-project-tags-2026-10-09' \
    -H "Authorization: Bearer $ANTHROPIC_API_KEY" \
    -d '{
          "tags": {
            "foo": "x"
          }
        }'
```

##### Response (200)

```json
{
  "claude_project_id": "claude_project_id",
  "tags": {
    "foo": "string"
  },
  "type": "project_tags"
}
```

## Organization › Claude Code › Managed Settings › Configuration

### Get Claude Code Managed Settings Configuration

**GET** `/v1/organizations/claude_code/managed_settings/configuration`

Retrieve the organization's Claude Code managed settings mode and RBAC Group order.

**Accepted credentials:** an organization-level Admin API key with the `read:claude_code_managed_settings` scope.

Every request must include the beta header `anthropic-beta: ce-claude-code-managed-settings-2026-10-06`. A request without it, or from an organization not enabled for this beta, returns `404`. The Claude Code Managed Settings API is in beta and is available to Claude Enterprise organizations only.

#### Headers

- `"anthropic-version": optional string`

  The version of the Claude API you want to use.

  Read more about versioning and our version history [here](https://platform.claude.com/docs/en/api/versioning?sdk=http).

- `"anthropic-beta": array of AnthropicBeta`

  This endpoint is in beta: requests must send `ce-claude-code-managed-settings-2026-10-06` in this header.

  - `string`

  - `"computer-use-2024-10-22"`

  - `"computer-use-2025-01-24"`

  - `"output-128k-2025-02-19"`

  - `"mcp-client-2025-04-04"`

  - `"mcp-client-2025-11-20"`

  - `"dev-full-thinking-2025-05-14"`

  - `"interleaved-thinking-2025-05-14"`

  - `"code-execution-2025-05-22"`

  - `"context-1m-2025-08-07"`

  - `"context-management-2025-06-27"`

  - `"model-context-window-exceeded-2025-08-26"`

  - `"fast-mode-2026-02-01"`

  - `"output-300k-2026-03-24"`

  - `"user-profiles-2026-03-24"`

  - `"user-profiles-2026-08-18"`

  - `"user-profiles-2026-09-04"`

  - `"advisor-tool-2026-03-01"`

  - `"managed-agents-2026-04-01"`

  - `"dreaming-2026-04-21"`

  - `"thinking-token-count-2026-05-13"`

  - `"server-side-fallback-2026-06-01"`

  - `"server-side-fallback-2026-07-01"`

  - `"fallback-credit-2026-06-01"`

  - `"fallback-credit-2026-07-01"`

  - `"agent-memory-2026-07-22"`

  - `"mid-conversation-tool-changes-2026-07-01"`

  - `"compact-2026-01-12"`

  - `"computer-use-2025-11-24"`

  - `"mcp-tunnels-2026-06-22"`

  - `"structured-outputs-2025-11-13"`

  - `"task-budgets-2026-03-13"`

  - `"thinking-display-updates-2026-08-18"`

  - `"mid-conversation-output-config-2026-07-01"`

  - `"thinking-binding-controls-2026-08-01"`

  - `"mid-conversation-system-clear-at-2026-08-21"`

  - `"compact-2026-09-04"`

  - `"inline-tools-2026-09-15"`

  - `"mcp-client-2026-09-15"`

  - `"ce-plugins-2026-09-01"`

  - `"spend-limit-reads-2026-09-26"`

  - `"telemetry-destinations-2026-08-11"`

  - `"webhooks-2026-10-07"`

  - `"admin-user-sign-out-2026-10-08"`

  - `"message-threads-2026-08-12"`

  - `"analytics-usage-cost-2026-08-24"`

  - `"experimental-claude-tag-2026-10-21"`

  - `"admin-ip-allowlist-2026-10-22"`

  - `"ce-claude-code-managed-settings-2026-10-06"`

  - `"ce-connectors-2026-09-16"`

  - `"ce-project-tags-2026-10-09"`

  - `"efs-2026-10-01"`

  - `"google-managed-data-controls-2026-09-01"`

  - `"mcp-client-2026-11-21"`

  - `"platform-efs-attestation-2026-11-05"`

  - `"resumption-2026-10-08"`

  - `"thinking-display-titles-2026-12-01"`

  - `"user-profiles-billing-2026-10-01"`

#### Returns

- `BetaClaudeCodeManagedSettingsConfiguration object`

  - `type: "claude_code_managed_settings_configuration"`

    Always `claude_code_managed_settings_configuration`.

    default: claude_code_managed_settings_configuration

  - `mode: BetaClaudeCodeManagedSettingsMode`

    How the organization serves managed settings. In `organization` mode every member receives the organization settings, which are set in claude.ai. In `rbac_groups` mode each member receives the settings of the first RBAC Group in `rbac_group_order` that they belong to. A member in none of them receives the default settings, or no settings if no default is set.

    - `BetaClaudeCodeManagedSettingsOrganizationMode object`

      - `type: "organization"`

        Always `organization`.

        default: organization

    - `BetaClaudeCodeManagedSettingsRBACGroupsMode object`

      - `type: "rbac_groups"`

        Always `rbac_groups`.

        default: rbac_groups

  - `mode_updated_at: string or null`

    When the mode last changed, in RFC 3339 format, or `null` if it never has.

    format: date-time

  - `rbac_group_order: array of string`

    The ID of every RBAC Group with settings, deleted groups included, highest precedence first.

  - `rbac_group_order_version: string`

    An opaque version of `rbac_group_order`, which changes whenever the order does. Send it back with a new order.

#### Example

```bash
curl https://api.anthropic.com/v1/organizations/claude_code/managed_settings/configuration \
    -H 'anthropic-version: 2026-10-21' \
    -H 'anthropic-beta: ce-claude-code-managed-settings-2026-10-06' \
    -H "Authorization: Bearer $ANTHROPIC_API_KEY"
```

##### Response (200)

```json
{
  "mode": {
    "type": "organization"
  },
  "mode_updated_at": "2019-12-27T18:11:19.117Z",
  "rbac_group_order": [
    "rbac_group_012rppKaSVsmTo6NqRDXQXNF"
  ],
  "rbac_group_order_version": "rbac_group_order_version",
  "type": "claude_code_managed_settings_configuration"
}
```

### Update Claude Code Managed Settings Configuration

**POST** `/v1/organizations/claude_code/managed_settings/configuration`

Change the organization's Claude Code managed settings mode, the RBAC Group order, or both, in one atomic write.

To change the order, send `rbac_group_order` with the `rbac_group_order_version` from the read the change is based on. If the order has changed since that read, the request returns `409`: read it again and retry. To switch modes only if the order has not changed, send the current `rbac_group_order` and `rbac_group_order_version` with the new `mode`.

A switch to `rbac_groups` mode with no RBAC Group settings and no default settings copies the organization settings into a new default, in the same write, so members keep the settings they had. The copy does not follow later changes to the organization settings. If the organization settings cannot be copied, the request returns `400` and changes nothing. If they cannot be read, are over 1 MiB or are not valid, setting the default settings first avoids the copy.

After a switch to `rbac_groups` mode, a member in no listed RBAC Group receives the default settings, or no settings if no default is set, not the organization settings.

**Accepted credentials:** an organization-level Admin API key with the `write:claude_code_managed_settings` scope.

Every request must include the beta header `anthropic-beta: ce-claude-code-managed-settings-2026-10-06`. A request without it, or from an organization not enabled for this beta, returns `404`. The Claude Code Managed Settings API is in beta and is available to Claude Enterprise organizations only.

A write that returns `503` may have applied. Retrying it is safe.

#### Headers

- `"anthropic-version": optional string`

  The version of the Claude API you want to use.

  Read more about versioning and our version history [here](https://platform.claude.com/docs/en/api/versioning?sdk=http).

- `"anthropic-beta": array of AnthropicBeta`

  This endpoint is in beta: requests must send `ce-claude-code-managed-settings-2026-10-06` in this header.

  - `string`

  - `"computer-use-2024-10-22"`

  - `"computer-use-2025-01-24"`

  - `"output-128k-2025-02-19"`

  - `"mcp-client-2025-04-04"`

  - `"mcp-client-2025-11-20"`

  - `"dev-full-thinking-2025-05-14"`

  - `"interleaved-thinking-2025-05-14"`

  - `"code-execution-2025-05-22"`

  - `"context-1m-2025-08-07"`

  - `"context-management-2025-06-27"`

  - `"model-context-window-exceeded-2025-08-26"`

  - `"fast-mode-2026-02-01"`

  - `"output-300k-2026-03-24"`

  - `"user-profiles-2026-03-24"`

  - `"user-profiles-2026-08-18"`

  - `"user-profiles-2026-09-04"`

  - `"advisor-tool-2026-03-01"`

  - `"managed-agents-2026-04-01"`

  - `"dreaming-2026-04-21"`

  - `"thinking-token-count-2026-05-13"`

  - `"server-side-fallback-2026-06-01"`

  - `"server-side-fallback-2026-07-01"`

  - `"fallback-credit-2026-06-01"`

  - `"fallback-credit-2026-07-01"`

  - `"agent-memory-2026-07-22"`

  - `"mid-conversation-tool-changes-2026-07-01"`

  - `"compact-2026-01-12"`

  - `"computer-use-2025-11-24"`

  - `"mcp-tunnels-2026-06-22"`

  - `"structured-outputs-2025-11-13"`

  - `"task-budgets-2026-03-13"`

  - `"thinking-display-updates-2026-08-18"`

  - `"mid-conversation-output-config-2026-07-01"`

  - `"thinking-binding-controls-2026-08-01"`

  - `"mid-conversation-system-clear-at-2026-08-21"`

  - `"compact-2026-09-04"`

  - `"inline-tools-2026-09-15"`

  - `"mcp-client-2026-09-15"`

  - `"ce-plugins-2026-09-01"`

  - `"spend-limit-reads-2026-09-26"`

  - `"telemetry-destinations-2026-08-11"`

  - `"webhooks-2026-10-07"`

  - `"admin-user-sign-out-2026-10-08"`

  - `"message-threads-2026-08-12"`

  - `"analytics-usage-cost-2026-08-24"`

  - `"experimental-claude-tag-2026-10-21"`

  - `"admin-ip-allowlist-2026-10-22"`

  - `"ce-claude-code-managed-settings-2026-10-06"`

  - `"ce-connectors-2026-09-16"`

  - `"ce-project-tags-2026-10-09"`

  - `"efs-2026-10-01"`

  - `"google-managed-data-controls-2026-09-01"`

  - `"mcp-client-2026-11-21"`

  - `"platform-efs-attestation-2026-11-05"`

  - `"resumption-2026-10-08"`

  - `"thinking-display-titles-2026-12-01"`

  - `"user-profiles-billing-2026-10-01"`

#### Body parameters

- `mode: optional BetaClaudeCodeManagedSettingsModeParam`

  The new mode, as an object such as `{"type": "rbac_groups"}`.

  - `BetaClaudeCodeManagedSettingsOrganizationModeParam object`

    - `type: "organization"`

  - `BetaClaudeCodeManagedSettingsRBACGroupsModeParam object`

    - `type: "rbac_groups"`

- `rbac_group_order: optional array of string`

  Every RBAC Group that has settings, each listed once, in the new order, highest precedence first. Requires `rbac_group_order_version`.

- `rbac_group_order_version: optional string`

  The `rbac_group_order_version` from the read this change is based on. Requires `rbac_group_order`.

#### Returns

- `BetaClaudeCodeManagedSettingsConfiguration object`

  - `type: "claude_code_managed_settings_configuration"`

    Always `claude_code_managed_settings_configuration`.

    default: claude_code_managed_settings_configuration

  - `mode: BetaClaudeCodeManagedSettingsMode`

    How the organization serves managed settings. In `organization` mode every member receives the organization settings, which are set in claude.ai. In `rbac_groups` mode each member receives the settings of the first RBAC Group in `rbac_group_order` that they belong to. A member in none of them receives the default settings, or no settings if no default is set.

    - `BetaClaudeCodeManagedSettingsOrganizationMode object`

      - `type: "organization"`

        Always `organization`.

        default: organization

    - `BetaClaudeCodeManagedSettingsRBACGroupsMode object`

      - `type: "rbac_groups"`

        Always `rbac_groups`.

        default: rbac_groups

  - `mode_updated_at: string or null`

    When the mode last changed, in RFC 3339 format, or `null` if it never has.

    format: date-time

  - `rbac_group_order: array of string`

    The ID of every RBAC Group with settings, deleted groups included, highest precedence first.

  - `rbac_group_order_version: string`

    An opaque version of `rbac_group_order`, which changes whenever the order does. Send it back with a new order.

#### Errors

Any method can also return the general [HTTP errors](https://platform.claude.com/docs/en/api/errors?sdk=http).

Each code below is the value of `error.details.error_code` in the response body.

- `cmek_key_disabled` (HTTP status 400)

  The workspace's customer-managed encryption key is disabled or revoked. Re-enable the key, then retry.

- `request_body_timeout` (HTTP status 400)

  The request body did not finish arriving in time, so nothing was done. Send a smaller body, or send it over a faster connection.

- `settings_document_limit_exceeded` (HTTP status 400)

  The organization has reached its limit of settings documents, counting unused ones. An owner can remove unused documents in claude.ai. Deleting a group's settings or clearing the default settings also frees a document, if nothing else uses it. None of these works once the organization has also reached its settings history limit.

- `settings_history_limit_exceeded` (HTTP status 400)

  The organization has reached its settings history limit, a cap on stored versions of its settings documents. Nothing in the API or claude.ai lowers the count, so contact support. Creating or deleting group settings, creating or clearing the default settings, and reordering are refused. Changing the mode still works, unless it would copy the organization settings into a new default.

- `sandbox_egress_restricted` (HTTP status 403)

  The request came from a Claude sandbox with restricted network access, which is not allowed to make this request. Send it from outside the sandbox, or from a sandbox with unrestricted network access.

#### Example

```bash
curl https://api.anthropic.com/v1/organizations/claude_code/managed_settings/configuration \
    -H 'Content-Type: application/json' \
    -H 'anthropic-version: 2026-10-21' \
    -H 'anthropic-beta: ce-claude-code-managed-settings-2026-10-06' \
    -H "Authorization: Bearer $ANTHROPIC_API_KEY" \
    -d '{}'
```

##### Response (200)

```json
{
  "mode": {
    "type": "organization"
  },
  "mode_updated_at": "2019-12-27T18:11:19.117Z",
  "rbac_group_order": [
    "rbac_group_012rppKaSVsmTo6NqRDXQXNF"
  ],
  "rbac_group_order_version": "rbac_group_order_version",
  "type": "claude_code_managed_settings_configuration"
}
```

## Organization › Claude Code › Managed Settings › RBAC Groups

### List RBAC Group Claude Code Managed Settings

**GET** `/v1/organizations/claude_code/managed_settings/rbac_groups`

List the RBAC Groups that have Claude Code managed settings, highest precedence first.

Each entry gives the group's status and timestamps, not its settings. The list includes deleted groups that still have settings, and leaves out the default settings. If the order changes between pages, the request returns `409`: list again from the first page.

**Accepted credentials:** an organization-level Admin API key with the `read:claude_code_managed_settings` scope.

Every request must include the beta header `anthropic-beta: ce-claude-code-managed-settings-2026-10-06`. A request without it, or from an organization not enabled for this beta, returns `404`. The Claude Code Managed Settings API is in beta and is available to Claude Enterprise organizations only.

#### Query parameters

- `limit: optional number`

  Number of items to return per page.

  Defaults to `20`. Ranges from `1` to `100`.

  minimum: 1, maximum: 100

- `page: optional string`

  Optionally set to the `next_page` token from the previous response.

#### Headers

- `"anthropic-version": optional string`

  The version of the Claude API you want to use.

  Read more about versioning and our version history [here](https://platform.claude.com/docs/en/api/versioning?sdk=http).

- `"anthropic-beta": array of AnthropicBeta`

  This endpoint is in beta: requests must send `ce-claude-code-managed-settings-2026-10-06` in this header.

  - `string`

  - `"computer-use-2024-10-22"`

  - `"computer-use-2025-01-24"`

  - `"output-128k-2025-02-19"`

  - `"mcp-client-2025-04-04"`

  - `"mcp-client-2025-11-20"`

  - `"dev-full-thinking-2025-05-14"`

  - `"interleaved-thinking-2025-05-14"`

  - `"code-execution-2025-05-22"`

  - `"context-1m-2025-08-07"`

  - `"context-management-2025-06-27"`

  - `"model-context-window-exceeded-2025-08-26"`

  - `"fast-mode-2026-02-01"`

  - `"output-300k-2026-03-24"`

  - `"user-profiles-2026-03-24"`

  - `"user-profiles-2026-08-18"`

  - `"user-profiles-2026-09-04"`

  - `"advisor-tool-2026-03-01"`

  - `"managed-agents-2026-04-01"`

  - `"dreaming-2026-04-21"`

  - `"thinking-token-count-2026-05-13"`

  - `"server-side-fallback-2026-06-01"`

  - `"server-side-fallback-2026-07-01"`

  - `"fallback-credit-2026-06-01"`

  - `"fallback-credit-2026-07-01"`

  - `"agent-memory-2026-07-22"`

  - `"mid-conversation-tool-changes-2026-07-01"`

  - `"compact-2026-01-12"`

  - `"computer-use-2025-11-24"`

  - `"mcp-tunnels-2026-06-22"`

  - `"structured-outputs-2025-11-13"`

  - `"task-budgets-2026-03-13"`

  - `"thinking-display-updates-2026-08-18"`

  - `"mid-conversation-output-config-2026-07-01"`

  - `"thinking-binding-controls-2026-08-01"`

  - `"mid-conversation-system-clear-at-2026-08-21"`

  - `"compact-2026-09-04"`

  - `"inline-tools-2026-09-15"`

  - `"mcp-client-2026-09-15"`

  - `"ce-plugins-2026-09-01"`

  - `"spend-limit-reads-2026-09-26"`

  - `"telemetry-destinations-2026-08-11"`

  - `"webhooks-2026-10-07"`

  - `"admin-user-sign-out-2026-10-08"`

  - `"message-threads-2026-08-12"`

  - `"analytics-usage-cost-2026-08-24"`

  - `"experimental-claude-tag-2026-10-21"`

  - `"admin-ip-allowlist-2026-10-22"`

  - `"ce-claude-code-managed-settings-2026-10-06"`

  - `"ce-connectors-2026-09-16"`

  - `"ce-project-tags-2026-10-09"`

  - `"efs-2026-10-01"`

  - `"google-managed-data-controls-2026-09-01"`

  - `"mcp-client-2026-11-21"`

  - `"platform-efs-attestation-2026-11-05"`

  - `"resumption-2026-10-08"`

  - `"thinking-display-titles-2026-12-01"`

  - `"user-profiles-billing-2026-10-01"`

#### Returns

- `data: array of BetaClaudeCodeRBACGroupManagedSettingsSummary`

  The RBAC Groups with settings on this page, highest precedence first.

  - `type: "claude_code_rbac_group_managed_settings_summary"`

    Always `claude_code_rbac_group_managed_settings_summary`.

    default: claude_code_rbac_group_managed_settings_summary

  - `created_at: string`

    When the settings document this group uses was first stored, in RFC 3339 format. This can be earlier than when the group got its settings, and it changes if the group gets a different document.

    format: date-time

  - `rbac_group_id: string`

    The RBAC Group's ID, prefixed `rbac_group_`.

  - `rbac_group_status: BetaClaudeCodeRBACGroupStatus`

    Whether the group is still one of the organization's RBAC Groups. Its `type` is `active` if it is, `deleted` if it is not, and `unknown` if that cannot be checked right now. A deleted group's settings stay in `rbac_group_order` but match no member.

    - `BetaClaudeCodeRBACGroupStatusActive object`

      - `type: "active"`

        Always `active`.

        default: active

    - `BetaClaudeCodeRBACGroupStatusDeleted object`

      - `type: "deleted"`

        Always `deleted`.

        default: deleted

    - `BetaClaudeCodeRBACGroupStatusUnknown object`

      - `type: "unknown"`

        Always `unknown`.

        default: unknown

  - `updated_at: string`

    When this group's settings or its position in the order last changed, in RFC 3339 format. Its position changes whenever the number of groups ahead of it changes.

    format: date-time

- `next_page: string or null`

  Token to provide in as `page` in the subsequent request to retrieve the next page of data.

#### Example

```bash
curl https://api.anthropic.com/v1/organizations/claude_code/managed_settings/rbac_groups \
    -H 'anthropic-version: 2026-10-21' \
    -H 'anthropic-beta: ce-claude-code-managed-settings-2026-10-06' \
    -H "Authorization: Bearer $ANTHROPIC_API_KEY"
```

##### Response (200)

```json
{
  "data": [
    {
      "created_at": "2019-12-27T18:11:19.117Z",
      "rbac_group_id": "rbac_group_012rppKaSVsmTo6NqRDXQXNF",
      "rbac_group_status": {
        "type": "active"
      },
      "type": "claude_code_rbac_group_managed_settings_summary",
      "updated_at": "2019-12-27T18:11:19.117Z"
    }
  ],
  "next_page": "next_page"
}
```

### Get RBAC Group Claude Code Managed Settings

**GET** `/v1/organizations/claude_code/managed_settings/rbac_groups/{rbac_group_id}`

Retrieve an RBAC Group's Claude Code managed settings.

**Accepted credentials:** an organization-level Admin API key with the `read:claude_code_managed_settings` scope.

Every request must include the beta header `anthropic-beta: ce-claude-code-managed-settings-2026-10-06`. A request without it, or from an organization not enabled for this beta, returns `404`. The Claude Code Managed Settings API is in beta and is available to Claude Enterprise organizations only.

#### Path parameters

- `rbac_group_id: string`

  The RBAC Group's ID, prefixed `rbac_group_`.

#### Headers

- `"anthropic-version": optional string`

  The version of the Claude API you want to use.

  Read more about versioning and our version history [here](https://platform.claude.com/docs/en/api/versioning?sdk=http).

- `"anthropic-beta": array of AnthropicBeta`

  This endpoint is in beta: requests must send `ce-claude-code-managed-settings-2026-10-06` in this header.

  - `string`

  - `"computer-use-2024-10-22"`

  - `"computer-use-2025-01-24"`

  - `"output-128k-2025-02-19"`

  - `"mcp-client-2025-04-04"`

  - `"mcp-client-2025-11-20"`

  - `"dev-full-thinking-2025-05-14"`

  - `"interleaved-thinking-2025-05-14"`

  - `"code-execution-2025-05-22"`

  - `"context-1m-2025-08-07"`

  - `"context-management-2025-06-27"`

  - `"model-context-window-exceeded-2025-08-26"`

  - `"fast-mode-2026-02-01"`

  - `"output-300k-2026-03-24"`

  - `"user-profiles-2026-03-24"`

  - `"user-profiles-2026-08-18"`

  - `"user-profiles-2026-09-04"`

  - `"advisor-tool-2026-03-01"`

  - `"managed-agents-2026-04-01"`

  - `"dreaming-2026-04-21"`

  - `"thinking-token-count-2026-05-13"`

  - `"server-side-fallback-2026-06-01"`

  - `"server-side-fallback-2026-07-01"`

  - `"fallback-credit-2026-06-01"`

  - `"fallback-credit-2026-07-01"`

  - `"agent-memory-2026-07-22"`

  - `"mid-conversation-tool-changes-2026-07-01"`

  - `"compact-2026-01-12"`

  - `"computer-use-2025-11-24"`

  - `"mcp-tunnels-2026-06-22"`

  - `"structured-outputs-2025-11-13"`

  - `"task-budgets-2026-03-13"`

  - `"thinking-display-updates-2026-08-18"`

  - `"mid-conversation-output-config-2026-07-01"`

  - `"thinking-binding-controls-2026-08-01"`

  - `"mid-conversation-system-clear-at-2026-08-21"`

  - `"compact-2026-09-04"`

  - `"inline-tools-2026-09-15"`

  - `"mcp-client-2026-09-15"`

  - `"ce-plugins-2026-09-01"`

  - `"spend-limit-reads-2026-09-26"`

  - `"telemetry-destinations-2026-08-11"`

  - `"webhooks-2026-10-07"`

  - `"admin-user-sign-out-2026-10-08"`

  - `"message-threads-2026-08-12"`

  - `"analytics-usage-cost-2026-08-24"`

  - `"experimental-claude-tag-2026-10-21"`

  - `"admin-ip-allowlist-2026-10-22"`

  - `"ce-claude-code-managed-settings-2026-10-06"`

  - `"ce-connectors-2026-09-16"`

  - `"ce-project-tags-2026-10-09"`

  - `"efs-2026-10-01"`

  - `"google-managed-data-controls-2026-09-01"`

  - `"mcp-client-2026-11-21"`

  - `"platform-efs-attestation-2026-11-05"`

  - `"resumption-2026-10-08"`

  - `"thinking-display-titles-2026-12-01"`

  - `"user-profiles-billing-2026-10-01"`

#### Returns

- `BetaClaudeCodeRBACGroupManagedSettings object`

  - `type: "claude_code_rbac_group_managed_settings"`

    Always `claude_code_rbac_group_managed_settings`.

    default: claude_code_rbac_group_managed_settings

  - `created_at: string`

    When the settings document this group uses was first stored, in RFC 3339 format. This can be earlier than when the group got its settings, and it changes if the group gets a different document.

    format: date-time

  - `rbac_group_id: string`

    The RBAC Group's ID, prefixed `rbac_group_`.

  - `rbac_group_status: BetaClaudeCodeRBACGroupStatus`

    Whether the group is still one of the organization's RBAC Groups. Its `type` is `active` if it is, `deleted` if it is not, and `unknown` if that cannot be checked right now. A deleted group's settings stay in `rbac_group_order` but match no member.

    - `BetaClaudeCodeRBACGroupStatusActive object`

      - `type: "active"`

        Always `active`.

        default: active

    - `BetaClaudeCodeRBACGroupStatusDeleted object`

      - `type: "deleted"`

        Always `deleted`.

        default: deleted

    - `BetaClaudeCodeRBACGroupStatusUnknown object`

      - `type: "unknown"`

        Always `unknown`.

        default: unknown

  - `settings: map[unknown] or null`

    The group's settings document, or `null` if it can no longer be read. Replacing it fixes this.

  - `updated_at: string`

    When this group's settings or its position in the order last changed, in RFC 3339 format. Its position changes whenever the number of groups ahead of it changes.

    format: date-time

#### Errors

Any method can also return the general [HTTP errors](https://platform.claude.com/docs/en/api/errors?sdk=http).

Each code below is the value of `error.details.error_code` in the response body.

- `cmek_feature_unsupported` (HTTP status 400)

  This stored settings document currently cannot be read or replaced. Contact support, or, if you no longer need these settings, delete the group's settings or clear the default.

- `cmek_key_disabled` (HTTP status 400)

  The workspace's customer-managed encryption key is disabled or revoked. Re-enable the key, then retry.

- `rbac_group_managed_settings_not_found` (HTTP status 404)

  This RBAC Group has no Claude Code managed settings.

#### Example

```bash
curl https://api.anthropic.com/v1/organizations/claude_code/managed_settings/rbac_groups/$RBAC_GROUP_ID \
    -H 'anthropic-version: 2026-10-21' \
    -H 'anthropic-beta: ce-claude-code-managed-settings-2026-10-06' \
    -H "Authorization: Bearer $ANTHROPIC_API_KEY"
```

##### Response (200)

```json
{
  "created_at": "2019-12-27T18:11:19.117Z",
  "rbac_group_id": "rbac_group_012rppKaSVsmTo6NqRDXQXNF",
  "rbac_group_status": {
    "type": "active"
  },
  "settings": {
    "foo": "bar"
  },
  "type": "claude_code_rbac_group_managed_settings",
  "updated_at": "2019-12-27T18:11:19.117Z"
}
```

### Set RBAC Group Claude Code Managed Settings

**POST** `/v1/organizations/claude_code/managed_settings/rbac_groups/{rbac_group_id}`

Create or replace an RBAC Group's Claude Code managed settings.

New settings join the end of `rbac_group_order`, and existing settings keep their place. Until the group is moved up, its members who also belong to an earlier group keep that group's settings. In `organization` mode a write changes no member's settings until the organization switches to `rbac_groups` mode. Once a group has settings, that switch no longer copies the organization settings into default settings, so members in no RBAC Group in `rbac_group_order` receive no settings unless you set the default settings before the switch.

Get the group's ID from the RBAC Groups API. One key can hold `read:rbac_groups` and `write:claude_code_managed_settings`.

**Accepted credentials:** an organization-level Admin API key with the `write:claude_code_managed_settings` scope.

Every request must include the beta header `anthropic-beta: ce-claude-code-managed-settings-2026-10-06`. A request without it, or from an organization not enabled for this beta, returns `404`. The Claude Code Managed Settings API is in beta and is available to Claude Enterprise organizations only.

A write that returns `503` may have applied. Retrying it is safe.

#### Path parameters

- `rbac_group_id: string`

  The RBAC Group's ID, prefixed `rbac_group_`.

#### Headers

- `"anthropic-version": optional string`

  The version of the Claude API you want to use.

  Read more about versioning and our version history [here](https://platform.claude.com/docs/en/api/versioning?sdk=http).

- `"anthropic-beta": array of AnthropicBeta`

  This endpoint is in beta: requests must send `ce-claude-code-managed-settings-2026-10-06` in this header.

  - `string`

  - `"computer-use-2024-10-22"`

  - `"computer-use-2025-01-24"`

  - `"output-128k-2025-02-19"`

  - `"mcp-client-2025-04-04"`

  - `"mcp-client-2025-11-20"`

  - `"dev-full-thinking-2025-05-14"`

  - `"interleaved-thinking-2025-05-14"`

  - `"code-execution-2025-05-22"`

  - `"context-1m-2025-08-07"`

  - `"context-management-2025-06-27"`

  - `"model-context-window-exceeded-2025-08-26"`

  - `"fast-mode-2026-02-01"`

  - `"output-300k-2026-03-24"`

  - `"user-profiles-2026-03-24"`

  - `"user-profiles-2026-08-18"`

  - `"user-profiles-2026-09-04"`

  - `"advisor-tool-2026-03-01"`

  - `"managed-agents-2026-04-01"`

  - `"dreaming-2026-04-21"`

  - `"thinking-token-count-2026-05-13"`

  - `"server-side-fallback-2026-06-01"`

  - `"server-side-fallback-2026-07-01"`

  - `"fallback-credit-2026-06-01"`

  - `"fallback-credit-2026-07-01"`

  - `"agent-memory-2026-07-22"`

  - `"mid-conversation-tool-changes-2026-07-01"`

  - `"compact-2026-01-12"`

  - `"computer-use-2025-11-24"`

  - `"mcp-tunnels-2026-06-22"`

  - `"structured-outputs-2025-11-13"`

  - `"task-budgets-2026-03-13"`

  - `"thinking-display-updates-2026-08-18"`

  - `"mid-conversation-output-config-2026-07-01"`

  - `"thinking-binding-controls-2026-08-01"`

  - `"mid-conversation-system-clear-at-2026-08-21"`

  - `"compact-2026-09-04"`

  - `"inline-tools-2026-09-15"`

  - `"mcp-client-2026-09-15"`

  - `"ce-plugins-2026-09-01"`

  - `"spend-limit-reads-2026-09-26"`

  - `"telemetry-destinations-2026-08-11"`

  - `"webhooks-2026-10-07"`

  - `"admin-user-sign-out-2026-10-08"`

  - `"message-threads-2026-08-12"`

  - `"analytics-usage-cost-2026-08-24"`

  - `"experimental-claude-tag-2026-10-21"`

  - `"admin-ip-allowlist-2026-10-22"`

  - `"ce-claude-code-managed-settings-2026-10-06"`

  - `"ce-connectors-2026-09-16"`

  - `"ce-project-tags-2026-10-09"`

  - `"efs-2026-10-01"`

  - `"google-managed-data-controls-2026-09-01"`

  - `"mcp-client-2026-11-21"`

  - `"platform-efs-attestation-2026-11-05"`

  - `"resumption-2026-10-08"`

  - `"thinking-display-titles-2026-12-01"`

  - `"user-profiles-billing-2026-10-01"`

#### Body parameters

- `settings: map[unknown]`

  The whole settings document, a JSON object of Claude Code managed settings. It replaces any stored document. At most 1 MiB, measured as compact JSON with non-ASCII characters written as Unicode escapes.

#### Returns

- `BetaClaudeCodeRBACGroupManagedSettings object`

  - `type: "claude_code_rbac_group_managed_settings"`

    Always `claude_code_rbac_group_managed_settings`.

    default: claude_code_rbac_group_managed_settings

  - `created_at: string`

    When the settings document this group uses was first stored, in RFC 3339 format. This can be earlier than when the group got its settings, and it changes if the group gets a different document.

    format: date-time

  - `rbac_group_id: string`

    The RBAC Group's ID, prefixed `rbac_group_`.

  - `rbac_group_status: BetaClaudeCodeRBACGroupStatus`

    Whether the group is still one of the organization's RBAC Groups. Its `type` is `active` if it is, `deleted` if it is not, and `unknown` if that cannot be checked right now. A deleted group's settings stay in `rbac_group_order` but match no member.

    - `BetaClaudeCodeRBACGroupStatusActive object`

      - `type: "active"`

        Always `active`.

        default: active

    - `BetaClaudeCodeRBACGroupStatusDeleted object`

      - `type: "deleted"`

        Always `deleted`.

        default: deleted

    - `BetaClaudeCodeRBACGroupStatusUnknown object`

      - `type: "unknown"`

        Always `unknown`.

        default: unknown

  - `settings: map[unknown] or null`

    The group's settings document, or `null` if it can no longer be read. Replacing it fixes this.

  - `updated_at: string`

    When this group's settings or its position in the order last changed, in RFC 3339 format. Its position changes whenever the number of groups ahead of it changes.

    format: date-time

#### Errors

Any method can also return the general [HTTP errors](https://platform.claude.com/docs/en/api/errors?sdk=http).

Each code below is the value of `error.details.error_code` in the response body.

- `cmek_feature_unsupported` (HTTP status 400)

  This stored settings document currently cannot be read or replaced. Contact support, or, if you no longer need these settings, delete the group's settings or clear the default.

- `cmek_key_disabled` (HTTP status 400)

  The workspace's customer-managed encryption key is disabled or revoked. Re-enable the key, then retry.

- `rbac_group_order_limit_exceeded` (HTTP status 400)

  The RBAC Group order already has the most groups allowed. Delete another group's settings first.

- `request_body_timeout` (HTTP status 400)

  The request body did not finish arriving in time, so nothing was done. Send a smaller body, or send it over a faster connection.

- `settings_document_limit_exceeded` (HTTP status 400)

  The organization has reached its limit of settings documents, counting unused ones. An owner can remove unused documents in claude.ai. Deleting a group's settings or clearing the default settings also frees a document, if nothing else uses it. None of these works once the organization has also reached its settings history limit.

- `settings_history_limit_exceeded` (HTTP status 400)

  The organization has reached its settings history limit, a cap on stored versions of its settings documents. Nothing in the API or claude.ai lowers the count, so contact support. Creating or deleting group settings, creating or clearing the default settings, and reordering are refused. Changing the mode still works, unless it would copy the organization settings into a new default.

- `sandbox_egress_restricted` (HTTP status 403)

  The request came from a Claude sandbox with restricted network access, which is not allowed to make this request. Send it from outside the sandbox, or from a sandbox with unrestricted network access.

- `rbac_group_not_found` (HTTP status 404)

  The RBAC Group is not one of the organization's groups.

#### Example

```bash
curl https://api.anthropic.com/v1/organizations/claude_code/managed_settings/rbac_groups/$RBAC_GROUP_ID \
    -H 'Content-Type: application/json' \
    -H 'anthropic-version: 2026-10-21' \
    -H 'anthropic-beta: ce-claude-code-managed-settings-2026-10-06' \
    -H "Authorization: Bearer $ANTHROPIC_API_KEY" \
    -d '{
          "settings": {
            "permissions": {
              "deny": [
                "Read(./.env)"
              ]
            }
          }
        }'
```

##### Response (200)

```json
{
  "created_at": "2019-12-27T18:11:19.117Z",
  "rbac_group_id": "rbac_group_012rppKaSVsmTo6NqRDXQXNF",
  "rbac_group_status": {
    "type": "active"
  },
  "settings": {
    "foo": "bar"
  },
  "type": "claude_code_rbac_group_managed_settings",
  "updated_at": "2019-12-27T18:11:19.117Z"
}
```

### Delete RBAC Group Claude Code Managed Settings

**DELETE** `/v1/organizations/claude_code/managed_settings/rbac_groups/{rbac_group_id}`

Delete an RBAC Group's Claude Code managed settings and remove the group from `rbac_group_order`.

A group with no settings returns `404` with the error code `rbac_group_managed_settings_not_found`. That code on a retry of a delete that returned `503` means the settings are gone.

**Accepted credentials:** an organization-level Admin API key with the `write:claude_code_managed_settings` scope.

Every request must include the beta header `anthropic-beta: ce-claude-code-managed-settings-2026-10-06`. A request without it, or from an organization not enabled for this beta, returns `404`. The Claude Code Managed Settings API is in beta and is available to Claude Enterprise organizations only.

A write that returns `503` may have applied. Retrying it is safe.

#### Path parameters

- `rbac_group_id: string`

  The RBAC Group's ID, prefixed `rbac_group_`.

#### Headers

- `"anthropic-version": optional string`

  The version of the Claude API you want to use.

  Read more about versioning and our version history [here](https://platform.claude.com/docs/en/api/versioning?sdk=http).

- `"anthropic-beta": array of AnthropicBeta`

  This endpoint is in beta: requests must send `ce-claude-code-managed-settings-2026-10-06` in this header.

  - `string`

  - `"computer-use-2024-10-22"`

  - `"computer-use-2025-01-24"`

  - `"output-128k-2025-02-19"`

  - `"mcp-client-2025-04-04"`

  - `"mcp-client-2025-11-20"`

  - `"dev-full-thinking-2025-05-14"`

  - `"interleaved-thinking-2025-05-14"`

  - `"code-execution-2025-05-22"`

  - `"context-1m-2025-08-07"`

  - `"context-management-2025-06-27"`

  - `"model-context-window-exceeded-2025-08-26"`

  - `"fast-mode-2026-02-01"`

  - `"output-300k-2026-03-24"`

  - `"user-profiles-2026-03-24"`

  - `"user-profiles-2026-08-18"`

  - `"user-profiles-2026-09-04"`

  - `"advisor-tool-2026-03-01"`

  - `"managed-agents-2026-04-01"`

  - `"dreaming-2026-04-21"`

  - `"thinking-token-count-2026-05-13"`

  - `"server-side-fallback-2026-06-01"`

  - `"server-side-fallback-2026-07-01"`

  - `"fallback-credit-2026-06-01"`

  - `"fallback-credit-2026-07-01"`

  - `"agent-memory-2026-07-22"`

  - `"mid-conversation-tool-changes-2026-07-01"`

  - `"compact-2026-01-12"`

  - `"computer-use-2025-11-24"`

  - `"mcp-tunnels-2026-06-22"`

  - `"structured-outputs-2025-11-13"`

  - `"task-budgets-2026-03-13"`

  - `"thinking-display-updates-2026-08-18"`

  - `"mid-conversation-output-config-2026-07-01"`

  - `"thinking-binding-controls-2026-08-01"`

  - `"mid-conversation-system-clear-at-2026-08-21"`

  - `"compact-2026-09-04"`

  - `"inline-tools-2026-09-15"`

  - `"mcp-client-2026-09-15"`

  - `"ce-plugins-2026-09-01"`

  - `"spend-limit-reads-2026-09-26"`

  - `"telemetry-destinations-2026-08-11"`

  - `"webhooks-2026-10-07"`

  - `"admin-user-sign-out-2026-10-08"`

  - `"message-threads-2026-08-12"`

  - `"analytics-usage-cost-2026-08-24"`

  - `"experimental-claude-tag-2026-10-21"`

  - `"admin-ip-allowlist-2026-10-22"`

  - `"ce-claude-code-managed-settings-2026-10-06"`

  - `"ce-connectors-2026-09-16"`

  - `"ce-project-tags-2026-10-09"`

  - `"efs-2026-10-01"`

  - `"google-managed-data-controls-2026-09-01"`

  - `"mcp-client-2026-11-21"`

  - `"platform-efs-attestation-2026-11-05"`

  - `"resumption-2026-10-08"`

  - `"thinking-display-titles-2026-12-01"`

  - `"user-profiles-billing-2026-10-01"`

#### Returns

- `BetaDeletedClaudeCodeRBACGroupManagedSettings object`

  - `type: "claude_code_rbac_group_managed_settings_deleted"`

    Always `claude_code_rbac_group_managed_settings_deleted`.

    default: claude_code_rbac_group_managed_settings_deleted

  - `rbac_group_id: string`

    The RBAC Group's ID, prefixed `rbac_group_`.

#### Errors

Any method can also return the general [HTTP errors](https://platform.claude.com/docs/en/api/errors?sdk=http).

Each code below is the value of `error.details.error_code` in the response body.

- `cmek_key_disabled` (HTTP status 400)

  The workspace's customer-managed encryption key is disabled or revoked. Re-enable the key, then retry.

- `settings_history_limit_exceeded` (HTTP status 400)

  The organization has reached its settings history limit, a cap on stored versions of its settings documents. Nothing in the API or claude.ai lowers the count, so contact support. Creating or deleting group settings, creating or clearing the default settings, and reordering are refused. Changing the mode still works, unless it would copy the organization settings into a new default.

- `sandbox_egress_restricted` (HTTP status 403)

  The request came from a Claude sandbox with restricted network access, which is not allowed to make this request. Send it from outside the sandbox, or from a sandbox with unrestricted network access.

- `rbac_group_managed_settings_not_found` (HTTP status 404)

  This RBAC Group has no Claude Code managed settings.

#### Example

```bash
curl https://api.anthropic.com/v1/organizations/claude_code/managed_settings/rbac_groups/$RBAC_GROUP_ID \
    -X DELETE \
    -H 'anthropic-version: 2026-10-21' \
    -H 'anthropic-beta: ce-claude-code-managed-settings-2026-10-06' \
    -H "Authorization: Bearer $ANTHROPIC_API_KEY"
```

##### Response (200)

```json
{
  "rbac_group_id": "rbac_group_012rppKaSVsmTo6NqRDXQXNF",
  "type": "claude_code_rbac_group_managed_settings_deleted"
}
```

## Organization › Claude Code › Managed Settings › RBAC Group Default

### Get RBAC Group Default Claude Code Managed Settings

**GET** `/v1/organizations/claude_code/managed_settings/rbac_group_default`

Retrieve the default Claude Code managed settings, which members who belong to no RBAC Group in `rbac_group_order` receive in `rbac_groups` mode.

**Accepted credentials:** an organization-level Admin API key with the `read:claude_code_managed_settings` scope.

Every request must include the beta header `anthropic-beta: ce-claude-code-managed-settings-2026-10-06`. A request without it, or from an organization not enabled for this beta, returns `404`. The Claude Code Managed Settings API is in beta and is available to Claude Enterprise organizations only.

#### Headers

- `"anthropic-version": optional string`

  The version of the Claude API you want to use.

  Read more about versioning and our version history [here](https://platform.claude.com/docs/en/api/versioning?sdk=http).

- `"anthropic-beta": array of AnthropicBeta`

  This endpoint is in beta: requests must send `ce-claude-code-managed-settings-2026-10-06` in this header.

  - `string`

  - `"computer-use-2024-10-22"`

  - `"computer-use-2025-01-24"`

  - `"output-128k-2025-02-19"`

  - `"mcp-client-2025-04-04"`

  - `"mcp-client-2025-11-20"`

  - `"dev-full-thinking-2025-05-14"`

  - `"interleaved-thinking-2025-05-14"`

  - `"code-execution-2025-05-22"`

  - `"context-1m-2025-08-07"`

  - `"context-management-2025-06-27"`

  - `"model-context-window-exceeded-2025-08-26"`

  - `"fast-mode-2026-02-01"`

  - `"output-300k-2026-03-24"`

  - `"user-profiles-2026-03-24"`

  - `"user-profiles-2026-08-18"`

  - `"user-profiles-2026-09-04"`

  - `"advisor-tool-2026-03-01"`

  - `"managed-agents-2026-04-01"`

  - `"dreaming-2026-04-21"`

  - `"thinking-token-count-2026-05-13"`

  - `"server-side-fallback-2026-06-01"`

  - `"server-side-fallback-2026-07-01"`

  - `"fallback-credit-2026-06-01"`

  - `"fallback-credit-2026-07-01"`

  - `"agent-memory-2026-07-22"`

  - `"mid-conversation-tool-changes-2026-07-01"`

  - `"compact-2026-01-12"`

  - `"computer-use-2025-11-24"`

  - `"mcp-tunnels-2026-06-22"`

  - `"structured-outputs-2025-11-13"`

  - `"task-budgets-2026-03-13"`

  - `"thinking-display-updates-2026-08-18"`

  - `"mid-conversation-output-config-2026-07-01"`

  - `"thinking-binding-controls-2026-08-01"`

  - `"mid-conversation-system-clear-at-2026-08-21"`

  - `"compact-2026-09-04"`

  - `"inline-tools-2026-09-15"`

  - `"mcp-client-2026-09-15"`

  - `"ce-plugins-2026-09-01"`

  - `"spend-limit-reads-2026-09-26"`

  - `"telemetry-destinations-2026-08-11"`

  - `"webhooks-2026-10-07"`

  - `"admin-user-sign-out-2026-10-08"`

  - `"message-threads-2026-08-12"`

  - `"analytics-usage-cost-2026-08-24"`

  - `"experimental-claude-tag-2026-10-21"`

  - `"admin-ip-allowlist-2026-10-22"`

  - `"ce-claude-code-managed-settings-2026-10-06"`

  - `"ce-connectors-2026-09-16"`

  - `"ce-project-tags-2026-10-09"`

  - `"efs-2026-10-01"`

  - `"google-managed-data-controls-2026-09-01"`

  - `"mcp-client-2026-11-21"`

  - `"platform-efs-attestation-2026-11-05"`

  - `"resumption-2026-10-08"`

  - `"thinking-display-titles-2026-12-01"`

  - `"user-profiles-billing-2026-10-01"`

#### Returns

- `BetaClaudeCodeRBACGroupDefaultManagedSettings object`

  - `type: "claude_code_rbac_group_default_managed_settings"`

    Always `claude_code_rbac_group_default_managed_settings`.

    default: claude_code_rbac_group_default_managed_settings

  - `settings: map[unknown] or null`

    The default settings document, or `null` if none are set or the document can no longer be read. To tell these apart, `updated_at` is `null` only when none are set. An unreadable document stays `null` until it is replaced.

  - `updated_at: string or null`

    When the default settings last changed, in RFC 3339 format, or `null` if none are set.

    format: date-time

#### Errors

Any method can also return the general [HTTP errors](https://platform.claude.com/docs/en/api/errors?sdk=http).

Each code below is the value of `error.details.error_code` in the response body.

- `cmek_feature_unsupported` (HTTP status 400)

  This stored settings document currently cannot be read or replaced. Contact support, or, if you no longer need these settings, delete the group's settings or clear the default.

- `cmek_key_disabled` (HTTP status 400)

  The workspace's customer-managed encryption key is disabled or revoked. Re-enable the key, then retry.

#### Example

```bash
curl https://api.anthropic.com/v1/organizations/claude_code/managed_settings/rbac_group_default \
    -H 'anthropic-version: 2026-10-21' \
    -H 'anthropic-beta: ce-claude-code-managed-settings-2026-10-06' \
    -H "Authorization: Bearer $ANTHROPIC_API_KEY"
```

##### Response (200)

```json
{
  "settings": {
    "foo": "bar"
  },
  "type": "claude_code_rbac_group_default_managed_settings",
  "updated_at": "2019-12-27T18:11:19.117Z"
}
```

### Update RBAC Group Default Claude Code Managed Settings

**POST** `/v1/organizations/claude_code/managed_settings/rbac_group_default`

Set or replace the default Claude Code managed settings, or clear them with `null`.

**Accepted credentials:** an organization-level Admin API key with the `write:claude_code_managed_settings` scope.

Every request must include the beta header `anthropic-beta: ce-claude-code-managed-settings-2026-10-06`. A request without it, or from an organization not enabled for this beta, returns `404`. The Claude Code Managed Settings API is in beta and is available to Claude Enterprise organizations only.

A write that returns `503` may have applied. Retrying it is safe.

#### Headers

- `"anthropic-version": optional string`

  The version of the Claude API you want to use.

  Read more about versioning and our version history [here](https://platform.claude.com/docs/en/api/versioning?sdk=http).

- `"anthropic-beta": array of AnthropicBeta`

  This endpoint is in beta: requests must send `ce-claude-code-managed-settings-2026-10-06` in this header.

  - `string`

  - `"computer-use-2024-10-22"`

  - `"computer-use-2025-01-24"`

  - `"output-128k-2025-02-19"`

  - `"mcp-client-2025-04-04"`

  - `"mcp-client-2025-11-20"`

  - `"dev-full-thinking-2025-05-14"`

  - `"interleaved-thinking-2025-05-14"`

  - `"code-execution-2025-05-22"`

  - `"context-1m-2025-08-07"`

  - `"context-management-2025-06-27"`

  - `"model-context-window-exceeded-2025-08-26"`

  - `"fast-mode-2026-02-01"`

  - `"output-300k-2026-03-24"`

  - `"user-profiles-2026-03-24"`

  - `"user-profiles-2026-08-18"`

  - `"user-profiles-2026-09-04"`

  - `"advisor-tool-2026-03-01"`

  - `"managed-agents-2026-04-01"`

  - `"dreaming-2026-04-21"`

  - `"thinking-token-count-2026-05-13"`

  - `"server-side-fallback-2026-06-01"`

  - `"server-side-fallback-2026-07-01"`

  - `"fallback-credit-2026-06-01"`

  - `"fallback-credit-2026-07-01"`

  - `"agent-memory-2026-07-22"`

  - `"mid-conversation-tool-changes-2026-07-01"`

  - `"compact-2026-01-12"`

  - `"computer-use-2025-11-24"`

  - `"mcp-tunnels-2026-06-22"`

  - `"structured-outputs-2025-11-13"`

  - `"task-budgets-2026-03-13"`

  - `"thinking-display-updates-2026-08-18"`

  - `"mid-conversation-output-config-2026-07-01"`

  - `"thinking-binding-controls-2026-08-01"`

  - `"mid-conversation-system-clear-at-2026-08-21"`

  - `"compact-2026-09-04"`

  - `"inline-tools-2026-09-15"`

  - `"mcp-client-2026-09-15"`

  - `"ce-plugins-2026-09-01"`

  - `"spend-limit-reads-2026-09-26"`

  - `"telemetry-destinations-2026-08-11"`

  - `"webhooks-2026-10-07"`

  - `"admin-user-sign-out-2026-10-08"`

  - `"message-threads-2026-08-12"`

  - `"analytics-usage-cost-2026-08-24"`

  - `"experimental-claude-tag-2026-10-21"`

  - `"admin-ip-allowlist-2026-10-22"`

  - `"ce-claude-code-managed-settings-2026-10-06"`

  - `"ce-connectors-2026-09-16"`

  - `"ce-project-tags-2026-10-09"`

  - `"efs-2026-10-01"`

  - `"google-managed-data-controls-2026-09-01"`

  - `"mcp-client-2026-11-21"`

  - `"platform-efs-attestation-2026-11-05"`

  - `"resumption-2026-10-08"`

  - `"thinking-display-titles-2026-12-01"`

  - `"user-profiles-billing-2026-10-01"`

#### Body parameters

- `settings: map[unknown] or null`

  The whole settings document, a JSON object of Claude Code managed settings. It replaces any stored document, or `null` clears the default settings. At most 1 MiB, measured as compact JSON with non-ASCII characters written as Unicode escapes.

#### Returns

- `BetaClaudeCodeRBACGroupDefaultManagedSettings object`

  - `type: "claude_code_rbac_group_default_managed_settings"`

    Always `claude_code_rbac_group_default_managed_settings`.

    default: claude_code_rbac_group_default_managed_settings

  - `settings: map[unknown] or null`

    The default settings document, or `null` if none are set or the document can no longer be read. To tell these apart, `updated_at` is `null` only when none are set. An unreadable document stays `null` until it is replaced.

  - `updated_at: string or null`

    When the default settings last changed, in RFC 3339 format, or `null` if none are set.

    format: date-time

#### Errors

Any method can also return the general [HTTP errors](https://platform.claude.com/docs/en/api/errors?sdk=http).

Each code below is the value of `error.details.error_code` in the response body.

- `cmek_feature_unsupported` (HTTP status 400)

  This stored settings document currently cannot be read or replaced. Contact support, or, if you no longer need these settings, delete the group's settings or clear the default.

- `cmek_key_disabled` (HTTP status 400)

  The workspace's customer-managed encryption key is disabled or revoked. Re-enable the key, then retry.

- `request_body_timeout` (HTTP status 400)

  The request body did not finish arriving in time, so nothing was done. Send a smaller body, or send it over a faster connection.

- `settings_document_limit_exceeded` (HTTP status 400)

  The organization has reached its limit of settings documents, counting unused ones. An owner can remove unused documents in claude.ai. Deleting a group's settings or clearing the default settings also frees a document, if nothing else uses it. None of these works once the organization has also reached its settings history limit.

- `settings_history_limit_exceeded` (HTTP status 400)

  The organization has reached its settings history limit, a cap on stored versions of its settings documents. Nothing in the API or claude.ai lowers the count, so contact support. Creating or deleting group settings, creating or clearing the default settings, and reordering are refused. Changing the mode still works, unless it would copy the organization settings into a new default.

- `sandbox_egress_restricted` (HTTP status 403)

  The request came from a Claude sandbox with restricted network access, which is not allowed to make this request. Send it from outside the sandbox, or from a sandbox with unrestricted network access.

#### Example

```bash
curl https://api.anthropic.com/v1/organizations/claude_code/managed_settings/rbac_group_default \
    -H 'Content-Type: application/json' \
    -H 'anthropic-version: 2026-10-21' \
    -H 'anthropic-beta: ce-claude-code-managed-settings-2026-10-06' \
    -H "Authorization: Bearer $ANTHROPIC_API_KEY" \
    -d '{
          "settings": {
            "permissions": {
              "deny": [
                "Read(./.env)"
              ]
            }
          }
        }'
```

##### Response (200)

```json
{
  "settings": {
    "foo": "bar"
  },
  "type": "claude_code_rbac_group_default_managed_settings",
  "updated_at": "2019-12-27T18:11:19.117Z"
}
```

## Organization › Claude Tag › Slack Channels

### Set Up Slack Channel

**POST** `/v1/organizations/claude_tag/slack_channels`

Set a Slack channel up for Claude Tag and return it with its identifier. If the channel is already set up, whether in claude.ai, by Claude's first use in it or by an earlier request, the existing channel is returned, so the request can be repeated. `settings`, when sent, is applied as an update applies it. Before a channel is set up, Claude's Slack app confirms with Slack that the channel is in the workspace, is not archived and is visible to the app; a channel that fails the confirmation returns 404. Setting the channel up and applying `settings` are two steps: when the second is refused, the response is the refusal, the channel stays set up with every setting unset, and the error's `details.slack_channel_id` holds the channel's identifier.

#### Headers

- `"anthropic-version": optional string`

  The version of the Claude API you want to use.

  Read more about versioning and our version history [here](https://platform.claude.com/docs/en/api/versioning?sdk=http).

- `"anthropic-beta": optional array of AnthropicBeta`

  This endpoint is in beta: requests must send `experimental-claude-tag-2026-10-21` in this header.

  - `string`

  - `"computer-use-2024-10-22"`

  - `"computer-use-2025-01-24"`

  - `"output-128k-2025-02-19"`

  - `"mcp-client-2025-04-04"`

  - `"mcp-client-2025-11-20"`

  - `"dev-full-thinking-2025-05-14"`

  - `"interleaved-thinking-2025-05-14"`

  - `"code-execution-2025-05-22"`

  - `"context-1m-2025-08-07"`

  - `"context-management-2025-06-27"`

  - `"model-context-window-exceeded-2025-08-26"`

  - `"fast-mode-2026-02-01"`

  - `"output-300k-2026-03-24"`

  - `"user-profiles-2026-03-24"`

  - `"user-profiles-2026-08-18"`

  - `"user-profiles-2026-09-04"`

  - `"advisor-tool-2026-03-01"`

  - `"managed-agents-2026-04-01"`

  - `"dreaming-2026-04-21"`

  - `"thinking-token-count-2026-05-13"`

  - `"server-side-fallback-2026-06-01"`

  - `"server-side-fallback-2026-07-01"`

  - `"fallback-credit-2026-06-01"`

  - `"fallback-credit-2026-07-01"`

  - `"agent-memory-2026-07-22"`

  - `"mid-conversation-tool-changes-2026-07-01"`

  - `"compact-2026-01-12"`

  - `"computer-use-2025-11-24"`

  - `"mcp-tunnels-2026-06-22"`

  - `"structured-outputs-2025-11-13"`

  - `"task-budgets-2026-03-13"`

  - `"thinking-display-updates-2026-08-18"`

  - `"mid-conversation-output-config-2026-07-01"`

  - `"thinking-binding-controls-2026-08-01"`

  - `"mid-conversation-system-clear-at-2026-08-21"`

  - `"compact-2026-09-04"`

  - `"inline-tools-2026-09-15"`

  - `"mcp-client-2026-09-15"`

  - `"ce-plugins-2026-09-01"`

  - `"spend-limit-reads-2026-09-26"`

  - `"telemetry-destinations-2026-08-11"`

  - `"webhooks-2026-10-07"`

  - `"admin-user-sign-out-2026-10-08"`

  - `"message-threads-2026-08-12"`

  - `"analytics-usage-cost-2026-08-24"`

  - `"experimental-claude-tag-2026-10-21"`

  - `"admin-ip-allowlist-2026-10-22"`

  - `"ce-claude-code-managed-settings-2026-10-06"`

  - `"ce-connectors-2026-09-16"`

  - `"ce-project-tags-2026-10-09"`

  - `"efs-2026-10-01"`

  - `"google-managed-data-controls-2026-09-01"`

  - `"mcp-client-2026-11-21"`

  - `"platform-efs-attestation-2026-11-05"`

  - `"resumption-2026-10-08"`

  - `"thinking-display-titles-2026-12-01"`

  - `"user-profiles-billing-2026-10-01"`

#### Body parameters

- `slack: BetaClaudeTagSlackChannelIdentifiers`

  Slack's own identifiers for the channel to set up. The organization must own the workspace.

  - `channel_id: string`

    Slack's identifier for the channel, starting with `C` or `G`, such as `C0456EFGH`.

    minLength: 2, maxLength: 32

  - `workspace_id: string`

    Slack's identifier for the workspace the channel is in, starting with `T`, such as `T0123ABCD`.

    minLength: 2, maxLength: 32

- `settings: optional BetaClaudeTagSettingsCreate`

  Settings to store on the channel, applied as Update Slack Channel applies them.

  - `enabled: optional boolean or null`

    Whether Claude is on. `true` on a channel turns Claude on in it even when its workspace stores `false`. Null clears it.

  - `environment_id: optional string or null`

    The environment Claude's sessions run in: the identifier of an active environment of the organization, starting with `env_`, or of a self-hosted runner pool of the organization that every member may use, starting with `ccpool_`. Null clears it.

    minLength: 1, maxLength: 64

  - `guest_policy: optional BetaClaudeTagGuestPolicy or null`

    What Claude does in a channel while a Slack guest is in it. Null clears it.

    - `BetaClaudeTagGuestPolicyAllow object`

      Claude answers in the channel.

      - `type: "allow"`

    - `BetaClaudeTagGuestPolicyRestrict object`

      Claude does not answer in the channel.

      - `type: "restrict"`

    - `BetaClaudeTagGuestPolicyChannelOnly object`

      Claude answers with only the Bundles attached to the channel itself.

      - `type: "channel_only"`

  - `instructions: optional string or null`

    Instructions for Claude, up to 8,192 characters after leading and trailing white space is trimmed. Null or blank text clears them.

  - `model: optional string or null`

    The model Claude uses: the identifier of a model, or the name of a model line, that the organization is entitled to for Claude Tag. Null clears it.

    minLength: 1, maxLength: 128

  - `reply_mode: optional BetaClaudeTagReplyMode or null`

    How Claude takes part in the channel: `automatic`, `mention_only`, `always_awake` or `thread`. Only a channel takes one: an update of a workspace that sends a value is refused, and one that sends null changes nothing. Null never clears it: sent to a channel that stores none it changes nothing, and sent to a channel that stores one it is refused, because a stored reply mode can be changed but never cleared; a caller that wants Claude's default behavior sends `automatic`.

    - `BetaClaudeTagReplyModeAutomatic object`

      Claude reads along and joins in when it can help, and pauses on its own in quiet or busy channels.

      - `type: "automatic"`

    - `BetaClaudeTagReplyModeMentionOnly object`

      Claude replies only when it is @-mentioned.

      - `type: "mention_only"`

    - `BetaClaudeTagReplyModeAlwaysAwake object`

      Like `automatic`, but Claude never pauses on its own. Available where it is enabled for the channel.

      - `type: "always_awake"`

    - `BetaClaudeTagReplyModeThread object`

      Every new top-level message in the channel gets its own reply from Claude, in a thread under it. Available where it is enabled for the channel, and only once Claude has been used in the channel.

      - `type: "thread"`

#### Returns

- `BetaClaudeTagSlackChannel object`

  A Slack channel set up for Claude Tag, with the settings it stores or, with `include_inherited`, the settings that apply in it.

  - `type: "slack_channel"`

  - `id: string`

    The channel's identifier. Starts with `slch_`. It does not change for as long as the channel is set up, with one exception: a channel that is not configured can get a new one. A channel that is removed and set up again also has a new one. The old one keeps returning 404; look the channel up by its Slack identifiers for the new one.

  - `created_at: string`

    Time the channel was set up, by whichever route. It does not change for as long as `id` does not.

    format: date-time

  - `settings: BetaClaudeTagSettings`

    What the channel itself stores or, with `include_inherited`, what applies in it. `sources` says which.

    - `enabled: boolean or null`

      Whether Claude is on. The nearest settings level that sets it decides.

    - `environment_id: string or null`

      The environment Claude's sessions run in, starting with `env_`, or the identifier of a self-hosted runner pool, starting with `ccpool_`. The nearest settings level that sets it decides.

    - `guest_policy: BetaClaudeTagGuestPolicy or null`

      What Claude does in a channel while a Slack guest is in it. The nearest settings level that sets it decides.

      - `BetaClaudeTagGuestPolicyAllow object`

        Claude answers in the channel.

        - `type: "allow"`

      - `BetaClaudeTagGuestPolicyRestrict object`

        Claude does not answer in the channel.

        - `type: "restrict"`

      - `BetaClaudeTagGuestPolicyChannelOnly object`

        Claude answers with only the Bundles attached to the channel itself.

        - `type: "channel_only"`

    - `instructions: string or null`

      Instructions for Claude. Instructions add up: the text of every settings level that sets it is joined, broadest first.

    - `model: string or null`

      The model Claude uses: a model identifier or the name of a model line. The nearest settings level that sets it decides. When none does, Claude uses the product's default model.

    - `reply_mode: BetaClaudeTagReplyMode or null`

      How Claude takes part in the channel. Only a channel stores one, and no settings level passes one on, so it is always null on a workspace. Null on a channel means the channel stores none yet: Claude then follows the reply mode chosen in Slack, if one was, else `automatic`. A stored reply mode can be changed but never cleared.

      - `BetaClaudeTagReplyModeAutomatic object`

        Claude reads along and joins in when it can help, and pauses on its own in quiet or busy channels.

        - `type: "automatic"`

      - `BetaClaudeTagReplyModeMentionOnly object`

        Claude replies only when it is @-mentioned.

        - `type: "mention_only"`

      - `BetaClaudeTagReplyModeAlwaysAwake object`

        Like `automatic`, but Claude never pauses on its own. Available where it is enabled for the channel.

        - `type: "always_awake"`

      - `BetaClaudeTagReplyModeThread object`

        Every new top-level message in the channel gets its own reply from Claude, in a thread under it. Available where it is enabled for the channel, and only once Claude has been used in the channel.

        - `type: "thread"`

  - `slack: BetaClaudeTagSlackChannelIdentifiers`

    Slack's own identifiers for the channel.

    - `channel_id: string`

      Slack's identifier for the channel, starting with `C` or `G`, such as `C0456EFGH`.

      minLength: 2, maxLength: 32

    - `workspace_id: string`

      Slack's identifier for the workspace the channel is in, starting with `T`, such as `T0123ABCD`.

      minLength: 2, maxLength: 32

  - `sources: BetaClaudeTagSettingSources`

    For each setting, the settings level its value in `settings` comes from.

    - `enabled: BetaClaudeTagSettingSource or null`

      The settings level `enabled` comes from.

      - `BetaClaudeTagSlackChannelSettingSource object`

        The value comes from the addressed Slack channel itself.

        - `type: "slack_channel"`

        - `slack_channel_id: string`

          The channel's identifier, starting with `slch_`.

      - `BetaClaudeTagSlackWorkspaceSettingSource object`

        The value comes from a Slack workspace of the organization.

        - `type: "slack_workspace"`

        - `slack_workspace_id: string`

          The workspace's identifier, starting with `slws_`.

      - `BetaClaudeTagSlackParentChannelSettingSource object`

        The value comes from the channel that a code channel was started from. A parent channel contributes `instructions` and `environment_id` only.

        - `type: "slack_parent_channel"`

        - `slack_channel_id: string`

          The parent channel's identifier, starting with `slch_`.

      - `BetaClaudeTagSlackDefaultSettingSource object`

        The value comes from the organization's Slack defaults, which have no identifier.

        - `type: "slack_default"`

      - `BetaClaudeTagDefaultSettingSource object`

        No settings level sets a value, and the built-in default applies.

        - `type: "default"`

      - `BetaClaudeTagSlackGridChannelSettingSource object`

        The value comes from the addressed channel as it is set up under another workspace of its Enterprise Grid: a channel shared across the Grid keeps one Slack channel identifier in every workspace that sees it.

        - `type: "slack_grid_channel"`

        - `slack: BetaClaudeTagSlackChannelIdentifiers`

          Slack's own identifiers for the channel under that other workspace.

    - `environment_id: BetaClaudeTagSettingSource or null`

      The settings level `environment_id` comes from.

    - `guest_policy: BetaClaudeTagSettingSource or null`

      The settings level `guest_policy` comes from.

    - `instructions: array of BetaClaudeTagSettingSource`

      Every settings level that contributes text to `instructions`, broadest first, in the order their text is joined. Empty when none does.

      - `BetaClaudeTagSlackChannelSettingSource object`

        The value comes from the addressed Slack channel itself.

      - `BetaClaudeTagSlackWorkspaceSettingSource object`

        The value comes from a Slack workspace of the organization.

      - `BetaClaudeTagSlackParentChannelSettingSource object`

        The value comes from the channel that a code channel was started from. A parent channel contributes `instructions` and `environment_id` only.

      - `BetaClaudeTagSlackDefaultSettingSource object`

        The value comes from the organization's Slack defaults, which have no identifier.

      - `BetaClaudeTagDefaultSettingSource object`

        No settings level sets a value, and the built-in default applies.

      - `BetaClaudeTagSlackGridChannelSettingSource object`

        The value comes from the addressed channel as it is set up under another workspace of its Enterprise Grid: a channel shared across the Grid keeps one Slack channel identifier in every workspace that sees it.

    - `model: BetaClaudeTagSettingSource or null`

      The settings level `model` comes from.

    - `reply_mode: BetaClaudeTagSettingSource or null`

      The settings level `reply_mode` comes from: the channel when it stores one. With `include_inherited=true` and no stored mode it is `default`.

  - `updated_at: string`

    Time Claude Tag's record of the channel last changed. It moves on every change to a setting, and can also move when something no response holds changes, so a later value says to read the channel again, not that a setting changed. Attaching or detaching a Bundle does not by itself move it.

    format: date-time

#### Errors

Any method can also return the general [HTTP errors](https://platform.claude.com/docs/en/api/errors?sdk=http).

Each code below is the value of `error.details.error_code` in the response body.

- `slack_channel_set_up_settings_refused` (HTTP status 400)

  The request set the channel up, and `settings` was then refused. The channel stays set up with every setting unset.

- `api_key_scope_missing` (HTTP status 403)

  The API key lacks the scope the request needs: `read:claude_tag` for a read, `write:claude_tag` for a change.

- `claude_tag_writes_not_enabled` (HTTP status 403)

  Changes through the Claude Tag API are not enabled for the organization.

- `compliance_configuration_restricted` (HTTP status 403)

  The organization's compliance configuration does not let Claude Tag store anything new.

- `organization_level_scoped_api_key_required` (HTTP status 403)

  The credential is not a scoped API key that is bound at the organization level.

- `environment_not_found` (HTTP status 404)

  `settings.environment_id` names no Environment within the organization's reach.

- `slack_channel_set_up_environment_not_found` (HTTP status 404)

  `settings.environment_id` names no Environment within the organization's reach, and the request had set the channel up by then. The channel stays set up with every setting unset.

- `slack_channel_set_up_settings_conflict` (HTTP status 409)

  The request set the channel up, and something else then changed the channel or removed it. Nothing of `settings` was stored.

#### Example

```bash
curl https://api.anthropic.com/v1/organizations/claude_tag/slack_channels \
    -H 'Content-Type: application/json' \
    -H 'anthropic-version: 2026-10-21' \
    -H 'anthropic-beta: experimental-claude-tag-2026-10-21' \
    -H "Authorization: Bearer $ANTHROPIC_API_KEY" \
    -d '{
          "slack": {
            "channel_id": "C0456EFGH",
            "workspace_id": "T0123ABCD"
          },
          "settings": {
            "enabled": true,
            "instructions": "Keep replies short."
          }
        }'
```

##### Response (200)

```json
{
  "id": "id",
  "created_at": "2019-12-27T18:11:19.117Z",
  "settings": {
    "enabled": true,
    "environment_id": "environment_id",
    "guest_policy": {
      "type": "allow"
    },
    "instructions": "instructions",
    "model": "model",
    "reply_mode": {
      "type": "automatic"
    }
  },
  "slack": {
    "channel_id": "C0456EFGH",
    "workspace_id": "T0123ABCD"
  },
  "sources": {
    "enabled": {
      "slack_channel_id": "slack_channel_id",
      "type": "slack_channel"
    },
    "environment_id": {
      "slack_channel_id": "slack_channel_id",
      "type": "slack_channel"
    },
    "guest_policy": {
      "slack_channel_id": "slack_channel_id",
      "type": "slack_channel"
    },
    "instructions": [
      {
        "slack_channel_id": "slack_channel_id",
        "type": "slack_channel"
      }
    ],
    "model": {
      "slack_channel_id": "slack_channel_id",
      "type": "slack_channel"
    },
    "reply_mode": {
      "slack_channel_id": "slack_channel_id",
      "type": "slack_channel"
    }
  },
  "type": "slack_channel",
  "updated_at": "2019-12-27T18:11:19.117Z"
}
```

### List Slack Channels

**GET** `/v1/organizations/claude_tag/slack_channels`

List the set-up Slack channels of one Slack workspace, newest first by `created_at`. A channel that is not set up is not listed: Slack holds the full list of a workspace's channels. Pass `slack_channel_id` as well to look one channel up by its Slack identifiers: `data` then holds that channel, or is empty when it is not set up, and `limit` and `page` are ignored. A workspace that the organization owns only through a Slack Enterprise Grid returns 404 until it is set up. With `include_inherited=true` each channel's `settings` holds what applies in it, and the request fails with 503 rather than resolve against a settings level that could not be read. A `page` cursor resumes only a request with the same `include_inherited`.

#### Query parameters

- `slack_workspace_id: string`

  The Slack workspace whose channels to list: Slack's identifier for it, as in the channel object's `slack.workspace_id`, not the workspace object's `id`.

- `include_inherited: optional boolean`

  When `true`, `settings` holds what applies in each channel once the settings levels above it are taken into account, and every member of `sources` names the level a value comes from. When `false` or left out, `settings` holds what each channel itself stores.

- `limit: optional number`

  Number of items to return per page, between 1 and 100. Defaults to 20.

  format: int32, maximum: 100

- `page: optional string`

  Opaque cursor from a previous response's `next_page`.

- `slack_channel_id: optional string`

  Slack's identifier for one channel of that workspace, as in the channel object's `slack.channel_id`. It is not the channel object's `id`. With it `data` holds that channel alone, or nothing when the channel is not set up.

#### Headers

- `"anthropic-version": optional string`

  The version of the Claude API you want to use.

  Read more about versioning and our version history [here](https://platform.claude.com/docs/en/api/versioning?sdk=http).

- `"anthropic-beta": optional array of AnthropicBeta`

  This endpoint is in beta: requests must send `experimental-claude-tag-2026-10-21` in this header.

  - `string`

  - `"computer-use-2024-10-22"`

  - `"computer-use-2025-01-24"`

  - `"output-128k-2025-02-19"`

  - `"mcp-client-2025-04-04"`

  - `"mcp-client-2025-11-20"`

  - `"dev-full-thinking-2025-05-14"`

  - `"interleaved-thinking-2025-05-14"`

  - `"code-execution-2025-05-22"`

  - `"context-1m-2025-08-07"`

  - `"context-management-2025-06-27"`

  - `"model-context-window-exceeded-2025-08-26"`

  - `"fast-mode-2026-02-01"`

  - `"output-300k-2026-03-24"`

  - `"user-profiles-2026-03-24"`

  - `"user-profiles-2026-08-18"`

  - `"user-profiles-2026-09-04"`

  - `"advisor-tool-2026-03-01"`

  - `"managed-agents-2026-04-01"`

  - `"dreaming-2026-04-21"`

  - `"thinking-token-count-2026-05-13"`

  - `"server-side-fallback-2026-06-01"`

  - `"server-side-fallback-2026-07-01"`

  - `"fallback-credit-2026-06-01"`

  - `"fallback-credit-2026-07-01"`

  - `"agent-memory-2026-07-22"`

  - `"mid-conversation-tool-changes-2026-07-01"`

  - `"compact-2026-01-12"`

  - `"computer-use-2025-11-24"`

  - `"mcp-tunnels-2026-06-22"`

  - `"structured-outputs-2025-11-13"`

  - `"task-budgets-2026-03-13"`

  - `"thinking-display-updates-2026-08-18"`

  - `"mid-conversation-output-config-2026-07-01"`

  - `"thinking-binding-controls-2026-08-01"`

  - `"mid-conversation-system-clear-at-2026-08-21"`

  - `"compact-2026-09-04"`

  - `"inline-tools-2026-09-15"`

  - `"mcp-client-2026-09-15"`

  - `"ce-plugins-2026-09-01"`

  - `"spend-limit-reads-2026-09-26"`

  - `"telemetry-destinations-2026-08-11"`

  - `"webhooks-2026-10-07"`

  - `"admin-user-sign-out-2026-10-08"`

  - `"message-threads-2026-08-12"`

  - `"analytics-usage-cost-2026-08-24"`

  - `"experimental-claude-tag-2026-10-21"`

  - `"admin-ip-allowlist-2026-10-22"`

  - `"ce-claude-code-managed-settings-2026-10-06"`

  - `"ce-connectors-2026-09-16"`

  - `"ce-project-tags-2026-10-09"`

  - `"efs-2026-10-01"`

  - `"google-managed-data-controls-2026-09-01"`

  - `"mcp-client-2026-11-21"`

  - `"platform-efs-attestation-2026-11-05"`

  - `"resumption-2026-10-08"`

  - `"thinking-display-titles-2026-12-01"`

  - `"user-profiles-billing-2026-10-01"`

#### Returns

- `data: array of BetaClaudeTagSlackChannel`

  Channels on this page, newest first.

  - `type: "slack_channel"`

  - `id: string`

    The channel's identifier. Starts with `slch_`. It does not change for as long as the channel is set up, with one exception: a channel that is not configured can get a new one. A channel that is removed and set up again also has a new one. The old one keeps returning 404; look the channel up by its Slack identifiers for the new one.

  - `created_at: string`

    Time the channel was set up, by whichever route. It does not change for as long as `id` does not.

    format: date-time

  - `settings: BetaClaudeTagSettings`

    What the channel itself stores or, with `include_inherited`, what applies in it. `sources` says which.

    - `enabled: boolean or null`

      Whether Claude is on. The nearest settings level that sets it decides.

    - `environment_id: string or null`

      The environment Claude's sessions run in, starting with `env_`, or the identifier of a self-hosted runner pool, starting with `ccpool_`. The nearest settings level that sets it decides.

    - `guest_policy: BetaClaudeTagGuestPolicy or null`

      What Claude does in a channel while a Slack guest is in it. The nearest settings level that sets it decides.

      - `BetaClaudeTagGuestPolicyAllow object`

        Claude answers in the channel.

        - `type: "allow"`

      - `BetaClaudeTagGuestPolicyRestrict object`

        Claude does not answer in the channel.

        - `type: "restrict"`

      - `BetaClaudeTagGuestPolicyChannelOnly object`

        Claude answers with only the Bundles attached to the channel itself.

        - `type: "channel_only"`

    - `instructions: string or null`

      Instructions for Claude. Instructions add up: the text of every settings level that sets it is joined, broadest first.

    - `model: string or null`

      The model Claude uses: a model identifier or the name of a model line. The nearest settings level that sets it decides. When none does, Claude uses the product's default model.

    - `reply_mode: BetaClaudeTagReplyMode or null`

      How Claude takes part in the channel. Only a channel stores one, and no settings level passes one on, so it is always null on a workspace. Null on a channel means the channel stores none yet: Claude then follows the reply mode chosen in Slack, if one was, else `automatic`. A stored reply mode can be changed but never cleared.

      - `BetaClaudeTagReplyModeAutomatic object`

        Claude reads along and joins in when it can help, and pauses on its own in quiet or busy channels.

        - `type: "automatic"`

      - `BetaClaudeTagReplyModeMentionOnly object`

        Claude replies only when it is @-mentioned.

        - `type: "mention_only"`

      - `BetaClaudeTagReplyModeAlwaysAwake object`

        Like `automatic`, but Claude never pauses on its own. Available where it is enabled for the channel.

        - `type: "always_awake"`

      - `BetaClaudeTagReplyModeThread object`

        Every new top-level message in the channel gets its own reply from Claude, in a thread under it. Available where it is enabled for the channel, and only once Claude has been used in the channel.

        - `type: "thread"`

  - `slack: BetaClaudeTagSlackChannelIdentifiers`

    Slack's own identifiers for the channel.

    - `channel_id: string`

      Slack's identifier for the channel, starting with `C` or `G`, such as `C0456EFGH`.

      minLength: 2, maxLength: 32

    - `workspace_id: string`

      Slack's identifier for the workspace the channel is in, starting with `T`, such as `T0123ABCD`.

      minLength: 2, maxLength: 32

  - `sources: BetaClaudeTagSettingSources`

    For each setting, the settings level its value in `settings` comes from.

    - `enabled: BetaClaudeTagSettingSource or null`

      The settings level `enabled` comes from.

      - `BetaClaudeTagSlackChannelSettingSource object`

        The value comes from the addressed Slack channel itself.

        - `type: "slack_channel"`

        - `slack_channel_id: string`

          The channel's identifier, starting with `slch_`.

      - `BetaClaudeTagSlackWorkspaceSettingSource object`

        The value comes from a Slack workspace of the organization.

        - `type: "slack_workspace"`

        - `slack_workspace_id: string`

          The workspace's identifier, starting with `slws_`.

      - `BetaClaudeTagSlackParentChannelSettingSource object`

        The value comes from the channel that a code channel was started from. A parent channel contributes `instructions` and `environment_id` only.

        - `type: "slack_parent_channel"`

        - `slack_channel_id: string`

          The parent channel's identifier, starting with `slch_`.

      - `BetaClaudeTagSlackDefaultSettingSource object`

        The value comes from the organization's Slack defaults, which have no identifier.

        - `type: "slack_default"`

      - `BetaClaudeTagDefaultSettingSource object`

        No settings level sets a value, and the built-in default applies.

        - `type: "default"`

      - `BetaClaudeTagSlackGridChannelSettingSource object`

        The value comes from the addressed channel as it is set up under another workspace of its Enterprise Grid: a channel shared across the Grid keeps one Slack channel identifier in every workspace that sees it.

        - `type: "slack_grid_channel"`

        - `slack: BetaClaudeTagSlackChannelIdentifiers`

          Slack's own identifiers for the channel under that other workspace.

    - `environment_id: BetaClaudeTagSettingSource or null`

      The settings level `environment_id` comes from.

    - `guest_policy: BetaClaudeTagSettingSource or null`

      The settings level `guest_policy` comes from.

    - `instructions: array of BetaClaudeTagSettingSource`

      Every settings level that contributes text to `instructions`, broadest first, in the order their text is joined. Empty when none does.

      - `BetaClaudeTagSlackChannelSettingSource object`

        The value comes from the addressed Slack channel itself.

      - `BetaClaudeTagSlackWorkspaceSettingSource object`

        The value comes from a Slack workspace of the organization.

      - `BetaClaudeTagSlackParentChannelSettingSource object`

        The value comes from the channel that a code channel was started from. A parent channel contributes `instructions` and `environment_id` only.

      - `BetaClaudeTagSlackDefaultSettingSource object`

        The value comes from the organization's Slack defaults, which have no identifier.

      - `BetaClaudeTagDefaultSettingSource object`

        No settings level sets a value, and the built-in default applies.

      - `BetaClaudeTagSlackGridChannelSettingSource object`

        The value comes from the addressed channel as it is set up under another workspace of its Enterprise Grid: a channel shared across the Grid keeps one Slack channel identifier in every workspace that sees it.

    - `model: BetaClaudeTagSettingSource or null`

      The settings level `model` comes from.

    - `reply_mode: BetaClaudeTagSettingSource or null`

      The settings level `reply_mode` comes from: the channel when it stores one. With `include_inherited=true` and no stored mode it is `default`.

  - `updated_at: string`

    Time Claude Tag's record of the channel last changed. It moves on every change to a setting, and can also move when something no response holds changes, so a later value says to read the channel again, not that a setting changed. Attaching or detaching a Bundle does not by itself move it.

    format: date-time

- `next_page: string or null`

  Cursor for the next page. Null on the last page.

#### Errors

Any method can also return the general [HTTP errors](https://platform.claude.com/docs/en/api/errors?sdk=http).

Each code below is the value of `error.details.error_code` in the response body.

- `api_key_scope_missing` (HTTP status 403)

  The API key lacks the scope the request needs: `read:claude_tag` for a read, `write:claude_tag` for a change.

- `claude_tag_writes_not_enabled` (HTTP status 403)

  Changes through the Claude Tag API are not enabled for the organization.

- `compliance_configuration_restricted` (HTTP status 403)

  The organization's compliance configuration does not let Claude Tag store anything new.

- `organization_level_scoped_api_key_required` (HTTP status 403)

  The credential is not a scoped API key that is bound at the organization level.

#### Example

```bash
curl -G https://api.anthropic.com/v1/organizations/claude_tag/slack_channels \
    -H 'anthropic-version: 2026-10-21' \
    -H 'anthropic-beta: experimental-claude-tag-2026-10-21' \
    -H "Authorization: Bearer $ANTHROPIC_API_KEY" \
    -d 'slack_workspace_id=slack_workspace_id'
```

##### Response (200)

```json
{
  "data": [
    {
      "id": "id",
      "created_at": "2019-12-27T18:11:19.117Z",
      "settings": {
        "enabled": true,
        "environment_id": "environment_id",
        "guest_policy": {
          "type": "allow"
        },
        "instructions": "instructions",
        "model": "model",
        "reply_mode": {
          "type": "automatic"
        }
      },
      "slack": {
        "channel_id": "C0456EFGH",
        "workspace_id": "T0123ABCD"
      },
      "sources": {
        "enabled": {
          "slack_channel_id": "slack_channel_id",
          "type": "slack_channel"
        },
        "environment_id": {
          "slack_channel_id": "slack_channel_id",
          "type": "slack_channel"
        },
        "guest_policy": {
          "slack_channel_id": "slack_channel_id",
          "type": "slack_channel"
        },
        "instructions": [
          {
            "slack_channel_id": "slack_channel_id",
            "type": "slack_channel"
          }
        ],
        "model": {
          "slack_channel_id": "slack_channel_id",
          "type": "slack_channel"
        },
        "reply_mode": {
          "slack_channel_id": "slack_channel_id",
          "type": "slack_channel"
        }
      },
      "type": "slack_channel",
      "updated_at": "2019-12-27T18:11:19.117Z"
    }
  ],
  "next_page": "next_page"
}
```

### Get Slack Channel

**GET** `/v1/organizations/claude_tag/slack_channels/{id}`

Get one Slack channel and its settings. By default `settings` holds what the channel itself stores: a setting that is null there is not set on the channel and is inherited. With `include_inherited=true`, `settings` holds what applies in the channel once the settings levels above it are taken into account, and the request fails with 503 rather than resolve against a settings level that could not be read. Either way `sources` names the settings level each value comes from, so a caller tells the channel's own value from an inherited one by its source, not by whether it is null.

#### Path parameters

- `id: string`

  The channel's identifier, starting with `slch_`.

#### Query parameters

- `include_inherited: optional boolean`

  When `true`, `settings` holds what applies in the channel once the settings levels above it are taken into account, and every member of `sources` names the level a value comes from. When `false` or left out, `settings` holds what the channel itself stores.

#### Headers

- `"anthropic-version": optional string`

  The version of the Claude API you want to use.

  Read more about versioning and our version history [here](https://platform.claude.com/docs/en/api/versioning?sdk=http).

- `"anthropic-beta": optional array of AnthropicBeta`

  This endpoint is in beta: requests must send `experimental-claude-tag-2026-10-21` in this header.

  - `string`

  - `"computer-use-2024-10-22"`

  - `"computer-use-2025-01-24"`

  - `"output-128k-2025-02-19"`

  - `"mcp-client-2025-04-04"`

  - `"mcp-client-2025-11-20"`

  - `"dev-full-thinking-2025-05-14"`

  - `"interleaved-thinking-2025-05-14"`

  - `"code-execution-2025-05-22"`

  - `"context-1m-2025-08-07"`

  - `"context-management-2025-06-27"`

  - `"model-context-window-exceeded-2025-08-26"`

  - `"fast-mode-2026-02-01"`

  - `"output-300k-2026-03-24"`

  - `"user-profiles-2026-03-24"`

  - `"user-profiles-2026-08-18"`

  - `"user-profiles-2026-09-04"`

  - `"advisor-tool-2026-03-01"`

  - `"managed-agents-2026-04-01"`

  - `"dreaming-2026-04-21"`

  - `"thinking-token-count-2026-05-13"`

  - `"server-side-fallback-2026-06-01"`

  - `"server-side-fallback-2026-07-01"`

  - `"fallback-credit-2026-06-01"`

  - `"fallback-credit-2026-07-01"`

  - `"agent-memory-2026-07-22"`

  - `"mid-conversation-tool-changes-2026-07-01"`

  - `"compact-2026-01-12"`

  - `"computer-use-2025-11-24"`

  - `"mcp-tunnels-2026-06-22"`

  - `"structured-outputs-2025-11-13"`

  - `"task-budgets-2026-03-13"`

  - `"thinking-display-updates-2026-08-18"`

  - `"mid-conversation-output-config-2026-07-01"`

  - `"thinking-binding-controls-2026-08-01"`

  - `"mid-conversation-system-clear-at-2026-08-21"`

  - `"compact-2026-09-04"`

  - `"inline-tools-2026-09-15"`

  - `"mcp-client-2026-09-15"`

  - `"ce-plugins-2026-09-01"`

  - `"spend-limit-reads-2026-09-26"`

  - `"telemetry-destinations-2026-08-11"`

  - `"webhooks-2026-10-07"`

  - `"admin-user-sign-out-2026-10-08"`

  - `"message-threads-2026-08-12"`

  - `"analytics-usage-cost-2026-08-24"`

  - `"experimental-claude-tag-2026-10-21"`

  - `"admin-ip-allowlist-2026-10-22"`

  - `"ce-claude-code-managed-settings-2026-10-06"`

  - `"ce-connectors-2026-09-16"`

  - `"ce-project-tags-2026-10-09"`

  - `"efs-2026-10-01"`

  - `"google-managed-data-controls-2026-09-01"`

  - `"mcp-client-2026-11-21"`

  - `"platform-efs-attestation-2026-11-05"`

  - `"resumption-2026-10-08"`

  - `"thinking-display-titles-2026-12-01"`

  - `"user-profiles-billing-2026-10-01"`

#### Returns

- `BetaClaudeTagSlackChannel object`

  A Slack channel set up for Claude Tag, with the settings it stores or, with `include_inherited`, the settings that apply in it.

  - `type: "slack_channel"`

  - `id: string`

    The channel's identifier. Starts with `slch_`. It does not change for as long as the channel is set up, with one exception: a channel that is not configured can get a new one. A channel that is removed and set up again also has a new one. The old one keeps returning 404; look the channel up by its Slack identifiers for the new one.

  - `created_at: string`

    Time the channel was set up, by whichever route. It does not change for as long as `id` does not.

    format: date-time

  - `settings: BetaClaudeTagSettings`

    What the channel itself stores or, with `include_inherited`, what applies in it. `sources` says which.

    - `enabled: boolean or null`

      Whether Claude is on. The nearest settings level that sets it decides.

    - `environment_id: string or null`

      The environment Claude's sessions run in, starting with `env_`, or the identifier of a self-hosted runner pool, starting with `ccpool_`. The nearest settings level that sets it decides.

    - `guest_policy: BetaClaudeTagGuestPolicy or null`

      What Claude does in a channel while a Slack guest is in it. The nearest settings level that sets it decides.

      - `BetaClaudeTagGuestPolicyAllow object`

        Claude answers in the channel.

        - `type: "allow"`

      - `BetaClaudeTagGuestPolicyRestrict object`

        Claude does not answer in the channel.

        - `type: "restrict"`

      - `BetaClaudeTagGuestPolicyChannelOnly object`

        Claude answers with only the Bundles attached to the channel itself.

        - `type: "channel_only"`

    - `instructions: string or null`

      Instructions for Claude. Instructions add up: the text of every settings level that sets it is joined, broadest first.

    - `model: string or null`

      The model Claude uses: a model identifier or the name of a model line. The nearest settings level that sets it decides. When none does, Claude uses the product's default model.

    - `reply_mode: BetaClaudeTagReplyMode or null`

      How Claude takes part in the channel. Only a channel stores one, and no settings level passes one on, so it is always null on a workspace. Null on a channel means the channel stores none yet: Claude then follows the reply mode chosen in Slack, if one was, else `automatic`. A stored reply mode can be changed but never cleared.

      - `BetaClaudeTagReplyModeAutomatic object`

        Claude reads along and joins in when it can help, and pauses on its own in quiet or busy channels.

        - `type: "automatic"`

      - `BetaClaudeTagReplyModeMentionOnly object`

        Claude replies only when it is @-mentioned.

        - `type: "mention_only"`

      - `BetaClaudeTagReplyModeAlwaysAwake object`

        Like `automatic`, but Claude never pauses on its own. Available where it is enabled for the channel.

        - `type: "always_awake"`

      - `BetaClaudeTagReplyModeThread object`

        Every new top-level message in the channel gets its own reply from Claude, in a thread under it. Available where it is enabled for the channel, and only once Claude has been used in the channel.

        - `type: "thread"`

  - `slack: BetaClaudeTagSlackChannelIdentifiers`

    Slack's own identifiers for the channel.

    - `channel_id: string`

      Slack's identifier for the channel, starting with `C` or `G`, such as `C0456EFGH`.

      minLength: 2, maxLength: 32

    - `workspace_id: string`

      Slack's identifier for the workspace the channel is in, starting with `T`, such as `T0123ABCD`.

      minLength: 2, maxLength: 32

  - `sources: BetaClaudeTagSettingSources`

    For each setting, the settings level its value in `settings` comes from.

    - `enabled: BetaClaudeTagSettingSource or null`

      The settings level `enabled` comes from.

      - `BetaClaudeTagSlackChannelSettingSource object`

        The value comes from the addressed Slack channel itself.

        - `type: "slack_channel"`

        - `slack_channel_id: string`

          The channel's identifier, starting with `slch_`.

      - `BetaClaudeTagSlackWorkspaceSettingSource object`

        The value comes from a Slack workspace of the organization.

        - `type: "slack_workspace"`

        - `slack_workspace_id: string`

          The workspace's identifier, starting with `slws_`.

      - `BetaClaudeTagSlackParentChannelSettingSource object`

        The value comes from the channel that a code channel was started from. A parent channel contributes `instructions` and `environment_id` only.

        - `type: "slack_parent_channel"`

        - `slack_channel_id: string`

          The parent channel's identifier, starting with `slch_`.

      - `BetaClaudeTagSlackDefaultSettingSource object`

        The value comes from the organization's Slack defaults, which have no identifier.

        - `type: "slack_default"`

      - `BetaClaudeTagDefaultSettingSource object`

        No settings level sets a value, and the built-in default applies.

        - `type: "default"`

      - `BetaClaudeTagSlackGridChannelSettingSource object`

        The value comes from the addressed channel as it is set up under another workspace of its Enterprise Grid: a channel shared across the Grid keeps one Slack channel identifier in every workspace that sees it.

        - `type: "slack_grid_channel"`

        - `slack: BetaClaudeTagSlackChannelIdentifiers`

          Slack's own identifiers for the channel under that other workspace.

    - `environment_id: BetaClaudeTagSettingSource or null`

      The settings level `environment_id` comes from.

    - `guest_policy: BetaClaudeTagSettingSource or null`

      The settings level `guest_policy` comes from.

    - `instructions: array of BetaClaudeTagSettingSource`

      Every settings level that contributes text to `instructions`, broadest first, in the order their text is joined. Empty when none does.

      - `BetaClaudeTagSlackChannelSettingSource object`

        The value comes from the addressed Slack channel itself.

      - `BetaClaudeTagSlackWorkspaceSettingSource object`

        The value comes from a Slack workspace of the organization.

      - `BetaClaudeTagSlackParentChannelSettingSource object`

        The value comes from the channel that a code channel was started from. A parent channel contributes `instructions` and `environment_id` only.

      - `BetaClaudeTagSlackDefaultSettingSource object`

        The value comes from the organization's Slack defaults, which have no identifier.

      - `BetaClaudeTagDefaultSettingSource object`

        No settings level sets a value, and the built-in default applies.

      - `BetaClaudeTagSlackGridChannelSettingSource object`

        The value comes from the addressed channel as it is set up under another workspace of its Enterprise Grid: a channel shared across the Grid keeps one Slack channel identifier in every workspace that sees it.

    - `model: BetaClaudeTagSettingSource or null`

      The settings level `model` comes from.

    - `reply_mode: BetaClaudeTagSettingSource or null`

      The settings level `reply_mode` comes from: the channel when it stores one. With `include_inherited=true` and no stored mode it is `default`.

  - `updated_at: string`

    Time Claude Tag's record of the channel last changed. It moves on every change to a setting, and can also move when something no response holds changes, so a later value says to read the channel again, not that a setting changed. Attaching or detaching a Bundle does not by itself move it.

    format: date-time

#### Errors

Any method can also return the general [HTTP errors](https://platform.claude.com/docs/en/api/errors?sdk=http).

Each code below is the value of `error.details.error_code` in the response body.

- `api_key_scope_missing` (HTTP status 403)

  The API key lacks the scope the request needs: `read:claude_tag` for a read, `write:claude_tag` for a change.

- `claude_tag_writes_not_enabled` (HTTP status 403)

  Changes through the Claude Tag API are not enabled for the organization.

- `compliance_configuration_restricted` (HTTP status 403)

  The organization's compliance configuration does not let Claude Tag store anything new.

- `organization_level_scoped_api_key_required` (HTTP status 403)

  The credential is not a scoped API key that is bound at the organization level.

#### Example

```bash
curl https://api.anthropic.com/v1/organizations/claude_tag/slack_channels/$ID \
    -H 'anthropic-version: 2026-10-21' \
    -H 'anthropic-beta: experimental-claude-tag-2026-10-21' \
    -H "Authorization: Bearer $ANTHROPIC_API_KEY"
```

##### Response (200)

```json
{
  "id": "id",
  "created_at": "2019-12-27T18:11:19.117Z",
  "settings": {
    "enabled": true,
    "environment_id": "environment_id",
    "guest_policy": {
      "type": "allow"
    },
    "instructions": "instructions",
    "model": "model",
    "reply_mode": {
      "type": "automatic"
    }
  },
  "slack": {
    "channel_id": "C0456EFGH",
    "workspace_id": "T0123ABCD"
  },
  "sources": {
    "enabled": {
      "slack_channel_id": "slack_channel_id",
      "type": "slack_channel"
    },
    "environment_id": {
      "slack_channel_id": "slack_channel_id",
      "type": "slack_channel"
    },
    "guest_policy": {
      "slack_channel_id": "slack_channel_id",
      "type": "slack_channel"
    },
    "instructions": [
      {
        "slack_channel_id": "slack_channel_id",
        "type": "slack_channel"
      }
    ],
    "model": {
      "slack_channel_id": "slack_channel_id",
      "type": "slack_channel"
    },
    "reply_mode": {
      "slack_channel_id": "slack_channel_id",
      "type": "slack_channel"
    }
  },
  "type": "slack_channel",
  "updated_at": "2019-12-27T18:11:19.117Z"
}
```

### Update Slack Channel

**POST** `/v1/organizations/claude_tag/slack_channels/{id}`

Change the settings a Slack channel stores. The update is partial: a setting left out is unchanged, and a setting sent as null is cleared, so the channel inherits it. If any value is refused, no setting in the request is stored. A group direct message takes no settings and returns 400.

#### Path parameters

- `id: string`

  The channel's identifier, starting with `slch_`.

#### Headers

- `"anthropic-version": optional string`

  The version of the Claude API you want to use.

  Read more about versioning and our version history [here](https://platform.claude.com/docs/en/api/versioning?sdk=http).

- `"anthropic-beta": optional array of AnthropicBeta`

  This endpoint is in beta: requests must send `experimental-claude-tag-2026-10-21` in this header.

  - `string`

  - `"computer-use-2024-10-22"`

  - `"computer-use-2025-01-24"`

  - `"output-128k-2025-02-19"`

  - `"mcp-client-2025-04-04"`

  - `"mcp-client-2025-11-20"`

  - `"dev-full-thinking-2025-05-14"`

  - `"interleaved-thinking-2025-05-14"`

  - `"code-execution-2025-05-22"`

  - `"context-1m-2025-08-07"`

  - `"context-management-2025-06-27"`

  - `"model-context-window-exceeded-2025-08-26"`

  - `"fast-mode-2026-02-01"`

  - `"output-300k-2026-03-24"`

  - `"user-profiles-2026-03-24"`

  - `"user-profiles-2026-08-18"`

  - `"user-profiles-2026-09-04"`

  - `"advisor-tool-2026-03-01"`

  - `"managed-agents-2026-04-01"`

  - `"dreaming-2026-04-21"`

  - `"thinking-token-count-2026-05-13"`

  - `"server-side-fallback-2026-06-01"`

  - `"server-side-fallback-2026-07-01"`

  - `"fallback-credit-2026-06-01"`

  - `"fallback-credit-2026-07-01"`

  - `"agent-memory-2026-07-22"`

  - `"mid-conversation-tool-changes-2026-07-01"`

  - `"compact-2026-01-12"`

  - `"computer-use-2025-11-24"`

  - `"mcp-tunnels-2026-06-22"`

  - `"structured-outputs-2025-11-13"`

  - `"task-budgets-2026-03-13"`

  - `"thinking-display-updates-2026-08-18"`

  - `"mid-conversation-output-config-2026-07-01"`

  - `"thinking-binding-controls-2026-08-01"`

  - `"mid-conversation-system-clear-at-2026-08-21"`

  - `"compact-2026-09-04"`

  - `"inline-tools-2026-09-15"`

  - `"mcp-client-2026-09-15"`

  - `"ce-plugins-2026-09-01"`

  - `"spend-limit-reads-2026-09-26"`

  - `"telemetry-destinations-2026-08-11"`

  - `"webhooks-2026-10-07"`

  - `"admin-user-sign-out-2026-10-08"`

  - `"message-threads-2026-08-12"`

  - `"analytics-usage-cost-2026-08-24"`

  - `"experimental-claude-tag-2026-10-21"`

  - `"admin-ip-allowlist-2026-10-22"`

  - `"ce-claude-code-managed-settings-2026-10-06"`

  - `"ce-connectors-2026-09-16"`

  - `"ce-project-tags-2026-10-09"`

  - `"efs-2026-10-01"`

  - `"google-managed-data-controls-2026-09-01"`

  - `"mcp-client-2026-11-21"`

  - `"platform-efs-attestation-2026-11-05"`

  - `"resumption-2026-10-08"`

  - `"thinking-display-titles-2026-12-01"`

  - `"user-profiles-billing-2026-10-01"`

#### Body parameters

- `settings: BetaClaudeTagSettingsUpdate`

  The settings to change.

  - `enabled: optional boolean or null`

    Whether Claude is on. `true` on a channel turns Claude on in it even when its workspace stores `false`. Null clears it.

  - `environment_id: optional string or null`

    The environment Claude's sessions run in: the identifier of an active environment of the organization, starting with `env_`, or of a self-hosted runner pool of the organization that every member may use, starting with `ccpool_`. Null clears it.

    minLength: 1, maxLength: 64

  - `guest_policy: optional BetaClaudeTagGuestPolicy or null`

    What Claude does in a channel while a Slack guest is in it. Null clears it.

    - `BetaClaudeTagGuestPolicyAllow object`

      Claude answers in the channel.

      - `type: "allow"`

    - `BetaClaudeTagGuestPolicyRestrict object`

      Claude does not answer in the channel.

      - `type: "restrict"`

    - `BetaClaudeTagGuestPolicyChannelOnly object`

      Claude answers with only the Bundles attached to the channel itself.

      - `type: "channel_only"`

  - `instructions: optional string or null`

    Instructions for Claude, up to 8,192 characters after leading and trailing white space is trimmed. Null or blank text clears them.

  - `model: optional string or null`

    The model Claude uses: the identifier of a model, or the name of a model line, that the organization is entitled to for Claude Tag. Null clears it.

    minLength: 1, maxLength: 128

  - `reply_mode: optional BetaClaudeTagReplyMode or null`

    How Claude takes part in the channel: `automatic`, `mention_only`, `always_awake` or `thread`. Only a channel takes one: an update of a workspace that sends a value is refused, and one that sends null changes nothing. Null never clears it: sent to a channel that stores none it changes nothing, and sent to a channel that stores one it is refused, because a stored reply mode can be changed but never cleared; a caller that wants Claude's default behavior sends `automatic`.

    - `BetaClaudeTagReplyModeAutomatic object`

      Claude reads along and joins in when it can help, and pauses on its own in quiet or busy channels.

      - `type: "automatic"`

    - `BetaClaudeTagReplyModeMentionOnly object`

      Claude replies only when it is @-mentioned.

      - `type: "mention_only"`

    - `BetaClaudeTagReplyModeAlwaysAwake object`

      Like `automatic`, but Claude never pauses on its own. Available where it is enabled for the channel.

      - `type: "always_awake"`

    - `BetaClaudeTagReplyModeThread object`

      Every new top-level message in the channel gets its own reply from Claude, in a thread under it. Available where it is enabled for the channel, and only once Claude has been used in the channel.

      - `type: "thread"`

#### Returns

- `BetaClaudeTagSlackChannel object`

  A Slack channel set up for Claude Tag, with the settings it stores or, with `include_inherited`, the settings that apply in it.

  - `type: "slack_channel"`

  - `id: string`

    The channel's identifier. Starts with `slch_`. It does not change for as long as the channel is set up, with one exception: a channel that is not configured can get a new one. A channel that is removed and set up again also has a new one. The old one keeps returning 404; look the channel up by its Slack identifiers for the new one.

  - `created_at: string`

    Time the channel was set up, by whichever route. It does not change for as long as `id` does not.

    format: date-time

  - `settings: BetaClaudeTagSettings`

    What the channel itself stores or, with `include_inherited`, what applies in it. `sources` says which.

    - `enabled: boolean or null`

      Whether Claude is on. The nearest settings level that sets it decides.

    - `environment_id: string or null`

      The environment Claude's sessions run in, starting with `env_`, or the identifier of a self-hosted runner pool, starting with `ccpool_`. The nearest settings level that sets it decides.

    - `guest_policy: BetaClaudeTagGuestPolicy or null`

      What Claude does in a channel while a Slack guest is in it. The nearest settings level that sets it decides.

      - `BetaClaudeTagGuestPolicyAllow object`

        Claude answers in the channel.

        - `type: "allow"`

      - `BetaClaudeTagGuestPolicyRestrict object`

        Claude does not answer in the channel.

        - `type: "restrict"`

      - `BetaClaudeTagGuestPolicyChannelOnly object`

        Claude answers with only the Bundles attached to the channel itself.

        - `type: "channel_only"`

    - `instructions: string or null`

      Instructions for Claude. Instructions add up: the text of every settings level that sets it is joined, broadest first.

    - `model: string or null`

      The model Claude uses: a model identifier or the name of a model line. The nearest settings level that sets it decides. When none does, Claude uses the product's default model.

    - `reply_mode: BetaClaudeTagReplyMode or null`

      How Claude takes part in the channel. Only a channel stores one, and no settings level passes one on, so it is always null on a workspace. Null on a channel means the channel stores none yet: Claude then follows the reply mode chosen in Slack, if one was, else `automatic`. A stored reply mode can be changed but never cleared.

      - `BetaClaudeTagReplyModeAutomatic object`

        Claude reads along and joins in when it can help, and pauses on its own in quiet or busy channels.

        - `type: "automatic"`

      - `BetaClaudeTagReplyModeMentionOnly object`

        Claude replies only when it is @-mentioned.

        - `type: "mention_only"`

      - `BetaClaudeTagReplyModeAlwaysAwake object`

        Like `automatic`, but Claude never pauses on its own. Available where it is enabled for the channel.

        - `type: "always_awake"`

      - `BetaClaudeTagReplyModeThread object`

        Every new top-level message in the channel gets its own reply from Claude, in a thread under it. Available where it is enabled for the channel, and only once Claude has been used in the channel.

        - `type: "thread"`

  - `slack: BetaClaudeTagSlackChannelIdentifiers`

    Slack's own identifiers for the channel.

    - `channel_id: string`

      Slack's identifier for the channel, starting with `C` or `G`, such as `C0456EFGH`.

      minLength: 2, maxLength: 32

    - `workspace_id: string`

      Slack's identifier for the workspace the channel is in, starting with `T`, such as `T0123ABCD`.

      minLength: 2, maxLength: 32

  - `sources: BetaClaudeTagSettingSources`

    For each setting, the settings level its value in `settings` comes from.

    - `enabled: BetaClaudeTagSettingSource or null`

      The settings level `enabled` comes from.

      - `BetaClaudeTagSlackChannelSettingSource object`

        The value comes from the addressed Slack channel itself.

        - `type: "slack_channel"`

        - `slack_channel_id: string`

          The channel's identifier, starting with `slch_`.

      - `BetaClaudeTagSlackWorkspaceSettingSource object`

        The value comes from a Slack workspace of the organization.

        - `type: "slack_workspace"`

        - `slack_workspace_id: string`

          The workspace's identifier, starting with `slws_`.

      - `BetaClaudeTagSlackParentChannelSettingSource object`

        The value comes from the channel that a code channel was started from. A parent channel contributes `instructions` and `environment_id` only.

        - `type: "slack_parent_channel"`

        - `slack_channel_id: string`

          The parent channel's identifier, starting with `slch_`.

      - `BetaClaudeTagSlackDefaultSettingSource object`

        The value comes from the organization's Slack defaults, which have no identifier.

        - `type: "slack_default"`

      - `BetaClaudeTagDefaultSettingSource object`

        No settings level sets a value, and the built-in default applies.

        - `type: "default"`

      - `BetaClaudeTagSlackGridChannelSettingSource object`

        The value comes from the addressed channel as it is set up under another workspace of its Enterprise Grid: a channel shared across the Grid keeps one Slack channel identifier in every workspace that sees it.

        - `type: "slack_grid_channel"`

        - `slack: BetaClaudeTagSlackChannelIdentifiers`

          Slack's own identifiers for the channel under that other workspace.

    - `environment_id: BetaClaudeTagSettingSource or null`

      The settings level `environment_id` comes from.

    - `guest_policy: BetaClaudeTagSettingSource or null`

      The settings level `guest_policy` comes from.

    - `instructions: array of BetaClaudeTagSettingSource`

      Every settings level that contributes text to `instructions`, broadest first, in the order their text is joined. Empty when none does.

      - `BetaClaudeTagSlackChannelSettingSource object`

        The value comes from the addressed Slack channel itself.

      - `BetaClaudeTagSlackWorkspaceSettingSource object`

        The value comes from a Slack workspace of the organization.

      - `BetaClaudeTagSlackParentChannelSettingSource object`

        The value comes from the channel that a code channel was started from. A parent channel contributes `instructions` and `environment_id` only.

      - `BetaClaudeTagSlackDefaultSettingSource object`

        The value comes from the organization's Slack defaults, which have no identifier.

      - `BetaClaudeTagDefaultSettingSource object`

        No settings level sets a value, and the built-in default applies.

      - `BetaClaudeTagSlackGridChannelSettingSource object`

        The value comes from the addressed channel as it is set up under another workspace of its Enterprise Grid: a channel shared across the Grid keeps one Slack channel identifier in every workspace that sees it.

    - `model: BetaClaudeTagSettingSource or null`

      The settings level `model` comes from.

    - `reply_mode: BetaClaudeTagSettingSource or null`

      The settings level `reply_mode` comes from: the channel when it stores one. With `include_inherited=true` and no stored mode it is `default`.

  - `updated_at: string`

    Time Claude Tag's record of the channel last changed. It moves on every change to a setting, and can also move when something no response holds changes, so a later value says to read the channel again, not that a setting changed. Attaching or detaching a Bundle does not by itself move it.

    format: date-time

#### Errors

Any method can also return the general [HTTP errors](https://platform.claude.com/docs/en/api/errors?sdk=http).

Each code below is the value of `error.details.error_code` in the response body.

- `api_key_scope_missing` (HTTP status 403)

  The API key lacks the scope the request needs: `read:claude_tag` for a read, `write:claude_tag` for a change.

- `claude_tag_writes_not_enabled` (HTTP status 403)

  Changes through the Claude Tag API are not enabled for the organization.

- `compliance_configuration_restricted` (HTTP status 403)

  The organization's compliance configuration does not let Claude Tag store anything new.

- `organization_level_scoped_api_key_required` (HTTP status 403)

  The credential is not a scoped API key that is bound at the organization level.

- `environment_not_found` (HTTP status 404)

  `settings.environment_id` names no Environment within the organization's reach.

- `slack_channel_set_up_environment_not_found` (HTTP status 404)

  `settings.environment_id` names no Environment within the organization's reach, and the request had set the channel up by then. The channel stays set up with every setting unset.

- `slack_channel_set_up_settings_conflict` (HTTP status 409)

  The request set the channel up, and something else then changed the channel or removed it. Nothing of `settings` was stored.

#### Example

```bash
curl https://api.anthropic.com/v1/organizations/claude_tag/slack_channels/$ID \
    -H 'Content-Type: application/json' \
    -H 'anthropic-version: 2026-10-21' \
    -H 'anthropic-beta: experimental-claude-tag-2026-10-21' \
    -H "Authorization: Bearer $ANTHROPIC_API_KEY" \
    -d '{
          "settings": {}
        }'
```

##### Response (200)

```json
{
  "id": "id",
  "created_at": "2019-12-27T18:11:19.117Z",
  "settings": {
    "enabled": true,
    "environment_id": "environment_id",
    "guest_policy": {
      "type": "allow"
    },
    "instructions": "instructions",
    "model": "model",
    "reply_mode": {
      "type": "automatic"
    }
  },
  "slack": {
    "channel_id": "C0456EFGH",
    "workspace_id": "T0123ABCD"
  },
  "sources": {
    "enabled": {
      "slack_channel_id": "slack_channel_id",
      "type": "slack_channel"
    },
    "environment_id": {
      "slack_channel_id": "slack_channel_id",
      "type": "slack_channel"
    },
    "guest_policy": {
      "slack_channel_id": "slack_channel_id",
      "type": "slack_channel"
    },
    "instructions": [
      {
        "slack_channel_id": "slack_channel_id",
        "type": "slack_channel"
      }
    ],
    "model": {
      "slack_channel_id": "slack_channel_id",
      "type": "slack_channel"
    },
    "reply_mode": {
      "slack_channel_id": "slack_channel_id",
      "type": "slack_channel"
    }
  },
  "type": "slack_channel",
  "updated_at": "2019-12-27T18:11:19.117Z"
}
```

### Remove Slack Channel

**DELETE** `/v1/organizations/claude_tag/slack_channels/{id}`

Remove a Slack channel from Claude Tag. This deletes the channel's stored settings and its Bundle Targets at once, and then, in the background, the channel's sessions and their transcripts, its memory, its routines and the artifacts published from it. None of it can be restored. The channel in Slack and its messages are unchanged. The request is refused with 400 and `error.details.error_code` `slack_channel_enabled` while `enabled` resolves to `true` for the channel, as a read with `include_inherited=true` returns it: set `enabled` to `false` on the channel first. This guards against removing a channel in use by mistake; it is not a way to keep Claude out, because the removal deletes the channel's own `enabled: false` with its other settings, after which the channel inherits again and Claude's next use of it can set it up anew with a new identifier. The identifier returns 404 as soon as the request returns, so a repeated removal returns 404. A group direct message returns 400, and so does a channel that holds configuration this API does not manage.

#### Path parameters

- `id: string`

  The channel's identifier, starting with `slch_`.

#### Headers

- `"anthropic-version": optional string`

  The version of the Claude API you want to use.

  Read more about versioning and our version history [here](https://platform.claude.com/docs/en/api/versioning?sdk=http).

- `"anthropic-beta": optional array of AnthropicBeta`

  This endpoint is in beta: requests must send `experimental-claude-tag-2026-10-21` in this header.

  - `string`

  - `"computer-use-2024-10-22"`

  - `"computer-use-2025-01-24"`

  - `"output-128k-2025-02-19"`

  - `"mcp-client-2025-04-04"`

  - `"mcp-client-2025-11-20"`

  - `"dev-full-thinking-2025-05-14"`

  - `"interleaved-thinking-2025-05-14"`

  - `"code-execution-2025-05-22"`

  - `"context-1m-2025-08-07"`

  - `"context-management-2025-06-27"`

  - `"model-context-window-exceeded-2025-08-26"`

  - `"fast-mode-2026-02-01"`

  - `"output-300k-2026-03-24"`

  - `"user-profiles-2026-03-24"`

  - `"user-profiles-2026-08-18"`

  - `"user-profiles-2026-09-04"`

  - `"advisor-tool-2026-03-01"`

  - `"managed-agents-2026-04-01"`

  - `"dreaming-2026-04-21"`

  - `"thinking-token-count-2026-05-13"`

  - `"server-side-fallback-2026-06-01"`

  - `"server-side-fallback-2026-07-01"`

  - `"fallback-credit-2026-06-01"`

  - `"fallback-credit-2026-07-01"`

  - `"agent-memory-2026-07-22"`

  - `"mid-conversation-tool-changes-2026-07-01"`

  - `"compact-2026-01-12"`

  - `"computer-use-2025-11-24"`

  - `"mcp-tunnels-2026-06-22"`

  - `"structured-outputs-2025-11-13"`

  - `"task-budgets-2026-03-13"`

  - `"thinking-display-updates-2026-08-18"`

  - `"mid-conversation-output-config-2026-07-01"`

  - `"thinking-binding-controls-2026-08-01"`

  - `"mid-conversation-system-clear-at-2026-08-21"`

  - `"compact-2026-09-04"`

  - `"inline-tools-2026-09-15"`

  - `"mcp-client-2026-09-15"`

  - `"ce-plugins-2026-09-01"`

  - `"spend-limit-reads-2026-09-26"`

  - `"telemetry-destinations-2026-08-11"`

  - `"webhooks-2026-10-07"`

  - `"admin-user-sign-out-2026-10-08"`

  - `"message-threads-2026-08-12"`

  - `"analytics-usage-cost-2026-08-24"`

  - `"experimental-claude-tag-2026-10-21"`

  - `"admin-ip-allowlist-2026-10-22"`

  - `"ce-claude-code-managed-settings-2026-10-06"`

  - `"ce-connectors-2026-09-16"`

  - `"ce-project-tags-2026-10-09"`

  - `"efs-2026-10-01"`

  - `"google-managed-data-controls-2026-09-01"`

  - `"mcp-client-2026-11-21"`

  - `"platform-efs-attestation-2026-11-05"`

  - `"resumption-2026-10-08"`

  - `"thinking-display-titles-2026-12-01"`

  - `"user-profiles-billing-2026-10-01"`

#### Returns

- `BetaClaudeTagDeletedSlackChannel object`

  Confirms that a Slack channel was removed from Claude Tag.

  - `type: "slack_channel_deleted"`

  - `slack_channel_id: string`

    The removed channel's identifier, starting with `slch_`.

  - `id: string`

    **Deprecated**: Use `slack_channel_id` instead. It always has the same value as `id`.

    The removed channel's identifier.

#### Errors

Any method can also return the general [HTTP errors](https://platform.claude.com/docs/en/api/errors?sdk=http).

Each code below is the value of `error.details.error_code` in the response body.

- `api_key_scope_missing` (HTTP status 403)

  The API key lacks the scope the request needs: `read:claude_tag` for a read, `write:claude_tag` for a change.

- `claude_tag_writes_not_enabled` (HTTP status 403)

  Changes through the Claude Tag API are not enabled for the organization.

- `compliance_configuration_restricted` (HTTP status 403)

  The organization's compliance configuration does not let Claude Tag store anything new.

- `organization_level_scoped_api_key_required` (HTTP status 403)

  The credential is not a scoped API key that is bound at the organization level.

- `slack_channel_set_up_settings_conflict` (HTTP status 409)

  The request set the channel up, and something else then changed the channel or removed it. Nothing of `settings` was stored.

#### Example

```bash
curl https://api.anthropic.com/v1/organizations/claude_tag/slack_channels/$ID \
    -X DELETE \
    -H 'anthropic-version: 2026-10-21' \
    -H 'anthropic-beta: experimental-claude-tag-2026-10-21' \
    -H "Authorization: Bearer $ANTHROPIC_API_KEY"
```

##### Response (200)

```json
{
  "id": "id",
  "slack_channel_id": "slack_channel_id",
  "type": "slack_channel_deleted"
}
```

## Organization › Claude Tag › Slack Workspaces

### List Slack Workspaces

**GET** `/v1/organizations/claude_tag/slack_workspaces`

List the set-up Slack workspaces the organization owns, newest first by `created_at`. Pass `slack_workspace_id` to look one workspace up by its Slack identifier: `data` then holds that workspace, or is empty when it is not set up. A workspace of a Slack Enterprise Grid the organization has connected returns 404 until it is set up. With `include_inherited=true` each workspace's `settings` holds what applies in it, and the request fails with 503 rather than resolve against a settings level that could not be read. A `page` cursor resumes only a request with the same `include_inherited`.

#### Query parameters

- `include_inherited: optional boolean`

  When `true`, `settings` holds what applies in each workspace once the organization's Slack defaults are taken into account, and every member of `sources` names the level a value comes from. When `false` or left out, `settings` holds what each workspace itself stores.

- `limit: optional number`

  Number of items to return per page, between 1 and 100. Defaults to 20.

  format: int32, maximum: 100

- `page: optional string`

  Opaque cursor from a previous response's `next_page`.

- `slack_workspace_id: optional string`

  Slack's identifier for one workspace, as in the workspace object's `slack.workspace_id`, not its `id`. With it `data` holds that workspace alone, or nothing when it is not set up.

#### Headers

- `"anthropic-version": optional string`

  The version of the Claude API you want to use.

  Read more about versioning and our version history [here](https://platform.claude.com/docs/en/api/versioning?sdk=http).

- `"anthropic-beta": optional array of AnthropicBeta`

  This endpoint is in beta: requests must send `experimental-claude-tag-2026-10-21` in this header.

  - `string`

  - `"computer-use-2024-10-22"`

  - `"computer-use-2025-01-24"`

  - `"output-128k-2025-02-19"`

  - `"mcp-client-2025-04-04"`

  - `"mcp-client-2025-11-20"`

  - `"dev-full-thinking-2025-05-14"`

  - `"interleaved-thinking-2025-05-14"`

  - `"code-execution-2025-05-22"`

  - `"context-1m-2025-08-07"`

  - `"context-management-2025-06-27"`

  - `"model-context-window-exceeded-2025-08-26"`

  - `"fast-mode-2026-02-01"`

  - `"output-300k-2026-03-24"`

  - `"user-profiles-2026-03-24"`

  - `"user-profiles-2026-08-18"`

  - `"user-profiles-2026-09-04"`

  - `"advisor-tool-2026-03-01"`

  - `"managed-agents-2026-04-01"`

  - `"dreaming-2026-04-21"`

  - `"thinking-token-count-2026-05-13"`

  - `"server-side-fallback-2026-06-01"`

  - `"server-side-fallback-2026-07-01"`

  - `"fallback-credit-2026-06-01"`

  - `"fallback-credit-2026-07-01"`

  - `"agent-memory-2026-07-22"`

  - `"mid-conversation-tool-changes-2026-07-01"`

  - `"compact-2026-01-12"`

  - `"computer-use-2025-11-24"`

  - `"mcp-tunnels-2026-06-22"`

  - `"structured-outputs-2025-11-13"`

  - `"task-budgets-2026-03-13"`

  - `"thinking-display-updates-2026-08-18"`

  - `"mid-conversation-output-config-2026-07-01"`

  - `"thinking-binding-controls-2026-08-01"`

  - `"mid-conversation-system-clear-at-2026-08-21"`

  - `"compact-2026-09-04"`

  - `"inline-tools-2026-09-15"`

  - `"mcp-client-2026-09-15"`

  - `"ce-plugins-2026-09-01"`

  - `"spend-limit-reads-2026-09-26"`

  - `"telemetry-destinations-2026-08-11"`

  - `"webhooks-2026-10-07"`

  - `"admin-user-sign-out-2026-10-08"`

  - `"message-threads-2026-08-12"`

  - `"analytics-usage-cost-2026-08-24"`

  - `"experimental-claude-tag-2026-10-21"`

  - `"admin-ip-allowlist-2026-10-22"`

  - `"ce-claude-code-managed-settings-2026-10-06"`

  - `"ce-connectors-2026-09-16"`

  - `"ce-project-tags-2026-10-09"`

  - `"efs-2026-10-01"`

  - `"google-managed-data-controls-2026-09-01"`

  - `"mcp-client-2026-11-21"`

  - `"platform-efs-attestation-2026-11-05"`

  - `"resumption-2026-10-08"`

  - `"thinking-display-titles-2026-12-01"`

  - `"user-profiles-billing-2026-10-01"`

#### Returns

- `data: array of BetaClaudeTagSlackWorkspace`

  Workspaces on this page, newest first.

  - `type: "slack_workspace"`

  - `id: string`

    The workspace's identifier. Starts with `slws_`. It does not change for as long as the workspace is set up. A workspace that is removed and set up again has a new one, and the old one keeps returning 404; look the workspace up by its Slack identifier for the new one.

  - `created_at: string`

    Time the workspace was set up, by whichever route. It does not change for as long as `id` does not.

    format: date-time

  - `settings: BetaClaudeTagSettings`

    What the workspace itself stores or, with `include_inherited`, what applies in it. `sources` says which.

    - `enabled: boolean or null`

      Whether Claude is on. The nearest settings level that sets it decides.

    - `environment_id: string or null`

      The environment Claude's sessions run in, starting with `env_`, or the identifier of a self-hosted runner pool, starting with `ccpool_`. The nearest settings level that sets it decides.

    - `guest_policy: BetaClaudeTagGuestPolicy or null`

      What Claude does in a channel while a Slack guest is in it. The nearest settings level that sets it decides.

      - `BetaClaudeTagGuestPolicyAllow object`

        Claude answers in the channel.

        - `type: "allow"`

      - `BetaClaudeTagGuestPolicyRestrict object`

        Claude does not answer in the channel.

        - `type: "restrict"`

      - `BetaClaudeTagGuestPolicyChannelOnly object`

        Claude answers with only the Bundles attached to the channel itself.

        - `type: "channel_only"`

    - `instructions: string or null`

      Instructions for Claude. Instructions add up: the text of every settings level that sets it is joined, broadest first.

    - `model: string or null`

      The model Claude uses: a model identifier or the name of a model line. The nearest settings level that sets it decides. When none does, Claude uses the product's default model.

    - `reply_mode: BetaClaudeTagReplyMode or null`

      How Claude takes part in the channel. Only a channel stores one, and no settings level passes one on, so it is always null on a workspace. Null on a channel means the channel stores none yet: Claude then follows the reply mode chosen in Slack, if one was, else `automatic`. A stored reply mode can be changed but never cleared.

      - `BetaClaudeTagReplyModeAutomatic object`

        Claude reads along and joins in when it can help, and pauses on its own in quiet or busy channels.

        - `type: "automatic"`

      - `BetaClaudeTagReplyModeMentionOnly object`

        Claude replies only when it is @-mentioned.

        - `type: "mention_only"`

      - `BetaClaudeTagReplyModeAlwaysAwake object`

        Like `automatic`, but Claude never pauses on its own. Available where it is enabled for the channel.

        - `type: "always_awake"`

      - `BetaClaudeTagReplyModeThread object`

        Every new top-level message in the channel gets its own reply from Claude, in a thread under it. Available where it is enabled for the channel, and only once Claude has been used in the channel.

        - `type: "thread"`

  - `slack: BetaClaudeTagSlackWorkspaceIdentifiers`

    Slack's own identifier for the workspace.

    - `workspace_id: string`

      Slack's identifier for the workspace, starting with `T`, such as `T0123ABCD`.

  - `sources: BetaClaudeTagSettingSources`

    For each setting, the settings level its value in `settings` comes from.

    - `enabled: BetaClaudeTagSettingSource or null`

      The settings level `enabled` comes from.

      - `BetaClaudeTagSlackChannelSettingSource object`

        The value comes from the addressed Slack channel itself.

        - `type: "slack_channel"`

        - `slack_channel_id: string`

          The channel's identifier, starting with `slch_`.

      - `BetaClaudeTagSlackWorkspaceSettingSource object`

        The value comes from a Slack workspace of the organization.

        - `type: "slack_workspace"`

        - `slack_workspace_id: string`

          The workspace's identifier, starting with `slws_`.

      - `BetaClaudeTagSlackParentChannelSettingSource object`

        The value comes from the channel that a code channel was started from. A parent channel contributes `instructions` and `environment_id` only.

        - `type: "slack_parent_channel"`

        - `slack_channel_id: string`

          The parent channel's identifier, starting with `slch_`.

      - `BetaClaudeTagSlackDefaultSettingSource object`

        The value comes from the organization's Slack defaults, which have no identifier.

        - `type: "slack_default"`

      - `BetaClaudeTagDefaultSettingSource object`

        No settings level sets a value, and the built-in default applies.

        - `type: "default"`

      - `BetaClaudeTagSlackGridChannelSettingSource object`

        The value comes from the addressed channel as it is set up under another workspace of its Enterprise Grid: a channel shared across the Grid keeps one Slack channel identifier in every workspace that sees it.

        - `type: "slack_grid_channel"`

        - `slack: BetaClaudeTagSlackChannelIdentifiers`

          Slack's own identifiers for the channel under that other workspace.

          - `channel_id: string`

            Slack's identifier for the channel, starting with `C` or `G`, such as `C0456EFGH`.

            minLength: 2, maxLength: 32

          - `workspace_id: string`

            Slack's identifier for the workspace the channel is in, starting with `T`, such as `T0123ABCD`.

            minLength: 2, maxLength: 32

    - `environment_id: BetaClaudeTagSettingSource or null`

      The settings level `environment_id` comes from.

    - `guest_policy: BetaClaudeTagSettingSource or null`

      The settings level `guest_policy` comes from.

    - `instructions: array of BetaClaudeTagSettingSource`

      Every settings level that contributes text to `instructions`, broadest first, in the order their text is joined. Empty when none does.

      - `BetaClaudeTagSlackChannelSettingSource object`

        The value comes from the addressed Slack channel itself.

      - `BetaClaudeTagSlackWorkspaceSettingSource object`

        The value comes from a Slack workspace of the organization.

      - `BetaClaudeTagSlackParentChannelSettingSource object`

        The value comes from the channel that a code channel was started from. A parent channel contributes `instructions` and `environment_id` only.

      - `BetaClaudeTagSlackDefaultSettingSource object`

        The value comes from the organization's Slack defaults, which have no identifier.

      - `BetaClaudeTagDefaultSettingSource object`

        No settings level sets a value, and the built-in default applies.

      - `BetaClaudeTagSlackGridChannelSettingSource object`

        The value comes from the addressed channel as it is set up under another workspace of its Enterprise Grid: a channel shared across the Grid keeps one Slack channel identifier in every workspace that sees it.

    - `model: BetaClaudeTagSettingSource or null`

      The settings level `model` comes from.

    - `reply_mode: BetaClaudeTagSettingSource or null`

      The settings level `reply_mode` comes from: the channel when it stores one. With `include_inherited=true` and no stored mode it is `default`.

  - `updated_at: string`

    Time Claude Tag's record of the workspace last changed. It moves on every change to a setting, and can also move when something no response holds changes, so a later value says to read the workspace again, not that a setting changed. Attaching or detaching a Bundle does not by itself move it.

    format: date-time

- `next_page: string or null`

  Cursor for the next page. Null on the last page.

#### Errors

Any method can also return the general [HTTP errors](https://platform.claude.com/docs/en/api/errors?sdk=http).

Each code below is the value of `error.details.error_code` in the response body.

- `api_key_scope_missing` (HTTP status 403)

  The API key lacks the scope the request needs: `read:claude_tag` for a read, `write:claude_tag` for a change.

- `claude_tag_writes_not_enabled` (HTTP status 403)

  Changes through the Claude Tag API are not enabled for the organization.

- `compliance_configuration_restricted` (HTTP status 403)

  The organization's compliance configuration does not let Claude Tag store anything new.

- `organization_level_scoped_api_key_required` (HTTP status 403)

  The credential is not a scoped API key that is bound at the organization level.

#### Example

```bash
curl https://api.anthropic.com/v1/organizations/claude_tag/slack_workspaces \
    -H 'anthropic-version: 2026-10-21' \
    -H 'anthropic-beta: experimental-claude-tag-2026-10-21' \
    -H "Authorization: Bearer $ANTHROPIC_API_KEY"
```

##### Response (200)

```json
{
  "data": [
    {
      "id": "id",
      "created_at": "2019-12-27T18:11:19.117Z",
      "settings": {
        "enabled": true,
        "environment_id": "environment_id",
        "guest_policy": {
          "type": "allow"
        },
        "instructions": "instructions",
        "model": "model",
        "reply_mode": {
          "type": "automatic"
        }
      },
      "slack": {
        "workspace_id": "workspace_id"
      },
      "sources": {
        "enabled": {
          "slack_channel_id": "slack_channel_id",
          "type": "slack_channel"
        },
        "environment_id": {
          "slack_channel_id": "slack_channel_id",
          "type": "slack_channel"
        },
        "guest_policy": {
          "slack_channel_id": "slack_channel_id",
          "type": "slack_channel"
        },
        "instructions": [
          {
            "slack_channel_id": "slack_channel_id",
            "type": "slack_channel"
          }
        ],
        "model": {
          "slack_channel_id": "slack_channel_id",
          "type": "slack_channel"
        },
        "reply_mode": {
          "slack_channel_id": "slack_channel_id",
          "type": "slack_channel"
        }
      },
      "type": "slack_workspace",
      "updated_at": "2019-12-27T18:11:19.117Z"
    }
  ],
  "next_page": "next_page"
}
```

### Get Slack Workspace

**GET** `/v1/organizations/claude_tag/slack_workspaces/{id}`

Get one Slack workspace and its settings. By default `settings` holds what the workspace itself stores: a setting that is null there is not set on the workspace and is inherited. With `include_inherited=true`, `settings` holds what applies in the workspace once the organization's Slack defaults are taken into account, and the request fails with 503 rather than resolve against a settings level that could not be read. Either way `sources` names the settings level each value comes from.

#### Path parameters

- `id: string`

  The workspace's identifier, starting with `slws_`.

#### Query parameters

- `include_inherited: optional boolean`

  When `true`, `settings` holds what applies in the workspace once the organization's Slack defaults are taken into account, and every member of `sources` names the level a value comes from. When `false` or left out, `settings` holds what the workspace itself stores.

#### Headers

- `"anthropic-version": optional string`

  The version of the Claude API you want to use.

  Read more about versioning and our version history [here](https://platform.claude.com/docs/en/api/versioning?sdk=http).

- `"anthropic-beta": optional array of AnthropicBeta`

  This endpoint is in beta: requests must send `experimental-claude-tag-2026-10-21` in this header.

  - `string`

  - `"computer-use-2024-10-22"`

  - `"computer-use-2025-01-24"`

  - `"output-128k-2025-02-19"`

  - `"mcp-client-2025-04-04"`

  - `"mcp-client-2025-11-20"`

  - `"dev-full-thinking-2025-05-14"`

  - `"interleaved-thinking-2025-05-14"`

  - `"code-execution-2025-05-22"`

  - `"context-1m-2025-08-07"`

  - `"context-management-2025-06-27"`

  - `"model-context-window-exceeded-2025-08-26"`

  - `"fast-mode-2026-02-01"`

  - `"output-300k-2026-03-24"`

  - `"user-profiles-2026-03-24"`

  - `"user-profiles-2026-08-18"`

  - `"user-profiles-2026-09-04"`

  - `"advisor-tool-2026-03-01"`

  - `"managed-agents-2026-04-01"`

  - `"dreaming-2026-04-21"`

  - `"thinking-token-count-2026-05-13"`

  - `"server-side-fallback-2026-06-01"`

  - `"server-side-fallback-2026-07-01"`

  - `"fallback-credit-2026-06-01"`

  - `"fallback-credit-2026-07-01"`

  - `"agent-memory-2026-07-22"`

  - `"mid-conversation-tool-changes-2026-07-01"`

  - `"compact-2026-01-12"`

  - `"computer-use-2025-11-24"`

  - `"mcp-tunnels-2026-06-22"`

  - `"structured-outputs-2025-11-13"`

  - `"task-budgets-2026-03-13"`

  - `"thinking-display-updates-2026-08-18"`

  - `"mid-conversation-output-config-2026-07-01"`

  - `"thinking-binding-controls-2026-08-01"`

  - `"mid-conversation-system-clear-at-2026-08-21"`

  - `"compact-2026-09-04"`

  - `"inline-tools-2026-09-15"`

  - `"mcp-client-2026-09-15"`

  - `"ce-plugins-2026-09-01"`

  - `"spend-limit-reads-2026-09-26"`

  - `"telemetry-destinations-2026-08-11"`

  - `"webhooks-2026-10-07"`

  - `"admin-user-sign-out-2026-10-08"`

  - `"message-threads-2026-08-12"`

  - `"analytics-usage-cost-2026-08-24"`

  - `"experimental-claude-tag-2026-10-21"`

  - `"admin-ip-allowlist-2026-10-22"`

  - `"ce-claude-code-managed-settings-2026-10-06"`

  - `"ce-connectors-2026-09-16"`

  - `"ce-project-tags-2026-10-09"`

  - `"efs-2026-10-01"`

  - `"google-managed-data-controls-2026-09-01"`

  - `"mcp-client-2026-11-21"`

  - `"platform-efs-attestation-2026-11-05"`

  - `"resumption-2026-10-08"`

  - `"thinking-display-titles-2026-12-01"`

  - `"user-profiles-billing-2026-10-01"`

#### Returns

- `BetaClaudeTagSlackWorkspace object`

  A Slack workspace the organization has connected, itself or through its Slack Enterprise Grid, with the settings it stores or, with `include_inherited`, the settings that apply in it.

  - `type: "slack_workspace"`

  - `id: string`

    The workspace's identifier. Starts with `slws_`. It does not change for as long as the workspace is set up. A workspace that is removed and set up again has a new one, and the old one keeps returning 404; look the workspace up by its Slack identifier for the new one.

  - `created_at: string`

    Time the workspace was set up, by whichever route. It does not change for as long as `id` does not.

    format: date-time

  - `settings: BetaClaudeTagSettings`

    What the workspace itself stores or, with `include_inherited`, what applies in it. `sources` says which.

    - `enabled: boolean or null`

      Whether Claude is on. The nearest settings level that sets it decides.

    - `environment_id: string or null`

      The environment Claude's sessions run in, starting with `env_`, or the identifier of a self-hosted runner pool, starting with `ccpool_`. The nearest settings level that sets it decides.

    - `guest_policy: BetaClaudeTagGuestPolicy or null`

      What Claude does in a channel while a Slack guest is in it. The nearest settings level that sets it decides.

      - `BetaClaudeTagGuestPolicyAllow object`

        Claude answers in the channel.

        - `type: "allow"`

      - `BetaClaudeTagGuestPolicyRestrict object`

        Claude does not answer in the channel.

        - `type: "restrict"`

      - `BetaClaudeTagGuestPolicyChannelOnly object`

        Claude answers with only the Bundles attached to the channel itself.

        - `type: "channel_only"`

    - `instructions: string or null`

      Instructions for Claude. Instructions add up: the text of every settings level that sets it is joined, broadest first.

    - `model: string or null`

      The model Claude uses: a model identifier or the name of a model line. The nearest settings level that sets it decides. When none does, Claude uses the product's default model.

    - `reply_mode: BetaClaudeTagReplyMode or null`

      How Claude takes part in the channel. Only a channel stores one, and no settings level passes one on, so it is always null on a workspace. Null on a channel means the channel stores none yet: Claude then follows the reply mode chosen in Slack, if one was, else `automatic`. A stored reply mode can be changed but never cleared.

      - `BetaClaudeTagReplyModeAutomatic object`

        Claude reads along and joins in when it can help, and pauses on its own in quiet or busy channels.

        - `type: "automatic"`

      - `BetaClaudeTagReplyModeMentionOnly object`

        Claude replies only when it is @-mentioned.

        - `type: "mention_only"`

      - `BetaClaudeTagReplyModeAlwaysAwake object`

        Like `automatic`, but Claude never pauses on its own. Available where it is enabled for the channel.

        - `type: "always_awake"`

      - `BetaClaudeTagReplyModeThread object`

        Every new top-level message in the channel gets its own reply from Claude, in a thread under it. Available where it is enabled for the channel, and only once Claude has been used in the channel.

        - `type: "thread"`

  - `slack: BetaClaudeTagSlackWorkspaceIdentifiers`

    Slack's own identifier for the workspace.

    - `workspace_id: string`

      Slack's identifier for the workspace, starting with `T`, such as `T0123ABCD`.

  - `sources: BetaClaudeTagSettingSources`

    For each setting, the settings level its value in `settings` comes from.

    - `enabled: BetaClaudeTagSettingSource or null`

      The settings level `enabled` comes from.

      - `BetaClaudeTagSlackChannelSettingSource object`

        The value comes from the addressed Slack channel itself.

        - `type: "slack_channel"`

        - `slack_channel_id: string`

          The channel's identifier, starting with `slch_`.

      - `BetaClaudeTagSlackWorkspaceSettingSource object`

        The value comes from a Slack workspace of the organization.

        - `type: "slack_workspace"`

        - `slack_workspace_id: string`

          The workspace's identifier, starting with `slws_`.

      - `BetaClaudeTagSlackParentChannelSettingSource object`

        The value comes from the channel that a code channel was started from. A parent channel contributes `instructions` and `environment_id` only.

        - `type: "slack_parent_channel"`

        - `slack_channel_id: string`

          The parent channel's identifier, starting with `slch_`.

      - `BetaClaudeTagSlackDefaultSettingSource object`

        The value comes from the organization's Slack defaults, which have no identifier.

        - `type: "slack_default"`

      - `BetaClaudeTagDefaultSettingSource object`

        No settings level sets a value, and the built-in default applies.

        - `type: "default"`

      - `BetaClaudeTagSlackGridChannelSettingSource object`

        The value comes from the addressed channel as it is set up under another workspace of its Enterprise Grid: a channel shared across the Grid keeps one Slack channel identifier in every workspace that sees it.

        - `type: "slack_grid_channel"`

        - `slack: BetaClaudeTagSlackChannelIdentifiers`

          Slack's own identifiers for the channel under that other workspace.

          - `channel_id: string`

            Slack's identifier for the channel, starting with `C` or `G`, such as `C0456EFGH`.

            minLength: 2, maxLength: 32

          - `workspace_id: string`

            Slack's identifier for the workspace the channel is in, starting with `T`, such as `T0123ABCD`.

            minLength: 2, maxLength: 32

    - `environment_id: BetaClaudeTagSettingSource or null`

      The settings level `environment_id` comes from.

    - `guest_policy: BetaClaudeTagSettingSource or null`

      The settings level `guest_policy` comes from.

    - `instructions: array of BetaClaudeTagSettingSource`

      Every settings level that contributes text to `instructions`, broadest first, in the order their text is joined. Empty when none does.

      - `BetaClaudeTagSlackChannelSettingSource object`

        The value comes from the addressed Slack channel itself.

      - `BetaClaudeTagSlackWorkspaceSettingSource object`

        The value comes from a Slack workspace of the organization.

      - `BetaClaudeTagSlackParentChannelSettingSource object`

        The value comes from the channel that a code channel was started from. A parent channel contributes `instructions` and `environment_id` only.

      - `BetaClaudeTagSlackDefaultSettingSource object`

        The value comes from the organization's Slack defaults, which have no identifier.

      - `BetaClaudeTagDefaultSettingSource object`

        No settings level sets a value, and the built-in default applies.

      - `BetaClaudeTagSlackGridChannelSettingSource object`

        The value comes from the addressed channel as it is set up under another workspace of its Enterprise Grid: a channel shared across the Grid keeps one Slack channel identifier in every workspace that sees it.

    - `model: BetaClaudeTagSettingSource or null`

      The settings level `model` comes from.

    - `reply_mode: BetaClaudeTagSettingSource or null`

      The settings level `reply_mode` comes from: the channel when it stores one. With `include_inherited=true` and no stored mode it is `default`.

  - `updated_at: string`

    Time Claude Tag's record of the workspace last changed. It moves on every change to a setting, and can also move when something no response holds changes, so a later value says to read the workspace again, not that a setting changed. Attaching or detaching a Bundle does not by itself move it.

    format: date-time

#### Errors

Any method can also return the general [HTTP errors](https://platform.claude.com/docs/en/api/errors?sdk=http).

Each code below is the value of `error.details.error_code` in the response body.

- `api_key_scope_missing` (HTTP status 403)

  The API key lacks the scope the request needs: `read:claude_tag` for a read, `write:claude_tag` for a change.

- `claude_tag_writes_not_enabled` (HTTP status 403)

  Changes through the Claude Tag API are not enabled for the organization.

- `compliance_configuration_restricted` (HTTP status 403)

  The organization's compliance configuration does not let Claude Tag store anything new.

- `organization_level_scoped_api_key_required` (HTTP status 403)

  The credential is not a scoped API key that is bound at the organization level.

#### Example

```bash
curl https://api.anthropic.com/v1/organizations/claude_tag/slack_workspaces/$ID \
    -H 'anthropic-version: 2026-10-21' \
    -H 'anthropic-beta: experimental-claude-tag-2026-10-21' \
    -H "Authorization: Bearer $ANTHROPIC_API_KEY"
```

##### Response (200)

```json
{
  "id": "id",
  "created_at": "2019-12-27T18:11:19.117Z",
  "settings": {
    "enabled": true,
    "environment_id": "environment_id",
    "guest_policy": {
      "type": "allow"
    },
    "instructions": "instructions",
    "model": "model",
    "reply_mode": {
      "type": "automatic"
    }
  },
  "slack": {
    "workspace_id": "workspace_id"
  },
  "sources": {
    "enabled": {
      "slack_channel_id": "slack_channel_id",
      "type": "slack_channel"
    },
    "environment_id": {
      "slack_channel_id": "slack_channel_id",
      "type": "slack_channel"
    },
    "guest_policy": {
      "slack_channel_id": "slack_channel_id",
      "type": "slack_channel"
    },
    "instructions": [
      {
        "slack_channel_id": "slack_channel_id",
        "type": "slack_channel"
      }
    ],
    "model": {
      "slack_channel_id": "slack_channel_id",
      "type": "slack_channel"
    },
    "reply_mode": {
      "slack_channel_id": "slack_channel_id",
      "type": "slack_channel"
    }
  },
  "type": "slack_workspace",
  "updated_at": "2019-12-27T18:11:19.117Z"
}
```

### Update Slack Workspace

**POST** `/v1/organizations/claude_tag/slack_workspaces/{id}`

Change the settings a Slack workspace stores. The update is partial: a setting left out is unchanged, and a setting sent as null is cleared, so the workspace inherits it. If any value is refused, no setting in the request is stored.

#### Path parameters

- `id: string`

  The workspace's identifier, starting with `slws_`.

#### Headers

- `"anthropic-version": optional string`

  The version of the Claude API you want to use.

  Read more about versioning and our version history [here](https://platform.claude.com/docs/en/api/versioning?sdk=http).

- `"anthropic-beta": optional array of AnthropicBeta`

  This endpoint is in beta: requests must send `experimental-claude-tag-2026-10-21` in this header.

  - `string`

  - `"computer-use-2024-10-22"`

  - `"computer-use-2025-01-24"`

  - `"output-128k-2025-02-19"`

  - `"mcp-client-2025-04-04"`

  - `"mcp-client-2025-11-20"`

  - `"dev-full-thinking-2025-05-14"`

  - `"interleaved-thinking-2025-05-14"`

  - `"code-execution-2025-05-22"`

  - `"context-1m-2025-08-07"`

  - `"context-management-2025-06-27"`

  - `"model-context-window-exceeded-2025-08-26"`

  - `"fast-mode-2026-02-01"`

  - `"output-300k-2026-03-24"`

  - `"user-profiles-2026-03-24"`

  - `"user-profiles-2026-08-18"`

  - `"user-profiles-2026-09-04"`

  - `"advisor-tool-2026-03-01"`

  - `"managed-agents-2026-04-01"`

  - `"dreaming-2026-04-21"`

  - `"thinking-token-count-2026-05-13"`

  - `"server-side-fallback-2026-06-01"`

  - `"server-side-fallback-2026-07-01"`

  - `"fallback-credit-2026-06-01"`

  - `"fallback-credit-2026-07-01"`

  - `"agent-memory-2026-07-22"`

  - `"mid-conversation-tool-changes-2026-07-01"`

  - `"compact-2026-01-12"`

  - `"computer-use-2025-11-24"`

  - `"mcp-tunnels-2026-06-22"`

  - `"structured-outputs-2025-11-13"`

  - `"task-budgets-2026-03-13"`

  - `"thinking-display-updates-2026-08-18"`

  - `"mid-conversation-output-config-2026-07-01"`

  - `"thinking-binding-controls-2026-08-01"`

  - `"mid-conversation-system-clear-at-2026-08-21"`

  - `"compact-2026-09-04"`

  - `"inline-tools-2026-09-15"`

  - `"mcp-client-2026-09-15"`

  - `"ce-plugins-2026-09-01"`

  - `"spend-limit-reads-2026-09-26"`

  - `"telemetry-destinations-2026-08-11"`

  - `"webhooks-2026-10-07"`

  - `"admin-user-sign-out-2026-10-08"`

  - `"message-threads-2026-08-12"`

  - `"analytics-usage-cost-2026-08-24"`

  - `"experimental-claude-tag-2026-10-21"`

  - `"admin-ip-allowlist-2026-10-22"`

  - `"ce-claude-code-managed-settings-2026-10-06"`

  - `"ce-connectors-2026-09-16"`

  - `"ce-project-tags-2026-10-09"`

  - `"efs-2026-10-01"`

  - `"google-managed-data-controls-2026-09-01"`

  - `"mcp-client-2026-11-21"`

  - `"platform-efs-attestation-2026-11-05"`

  - `"resumption-2026-10-08"`

  - `"thinking-display-titles-2026-12-01"`

  - `"user-profiles-billing-2026-10-01"`

#### Body parameters

- `settings: BetaClaudeTagSettingsUpdate`

  The settings to change.

  - `enabled: optional boolean or null`

    Whether Claude is on. `true` on a channel turns Claude on in it even when its workspace stores `false`. Null clears it.

  - `environment_id: optional string or null`

    The environment Claude's sessions run in: the identifier of an active environment of the organization, starting with `env_`, or of a self-hosted runner pool of the organization that every member may use, starting with `ccpool_`. Null clears it.

    minLength: 1, maxLength: 64

  - `guest_policy: optional BetaClaudeTagGuestPolicy or null`

    What Claude does in a channel while a Slack guest is in it. Null clears it.

    - `BetaClaudeTagGuestPolicyAllow object`

      Claude answers in the channel.

      - `type: "allow"`

    - `BetaClaudeTagGuestPolicyRestrict object`

      Claude does not answer in the channel.

      - `type: "restrict"`

    - `BetaClaudeTagGuestPolicyChannelOnly object`

      Claude answers with only the Bundles attached to the channel itself.

      - `type: "channel_only"`

  - `instructions: optional string or null`

    Instructions for Claude, up to 8,192 characters after leading and trailing white space is trimmed. Null or blank text clears them.

  - `model: optional string or null`

    The model Claude uses: the identifier of a model, or the name of a model line, that the organization is entitled to for Claude Tag. Null clears it.

    minLength: 1, maxLength: 128

  - `reply_mode: optional BetaClaudeTagReplyMode or null`

    How Claude takes part in the channel: `automatic`, `mention_only`, `always_awake` or `thread`. Only a channel takes one: an update of a workspace that sends a value is refused, and one that sends null changes nothing. Null never clears it: sent to a channel that stores none it changes nothing, and sent to a channel that stores one it is refused, because a stored reply mode can be changed but never cleared; a caller that wants Claude's default behavior sends `automatic`.

    - `BetaClaudeTagReplyModeAutomatic object`

      Claude reads along and joins in when it can help, and pauses on its own in quiet or busy channels.

      - `type: "automatic"`

    - `BetaClaudeTagReplyModeMentionOnly object`

      Claude replies only when it is @-mentioned.

      - `type: "mention_only"`

    - `BetaClaudeTagReplyModeAlwaysAwake object`

      Like `automatic`, but Claude never pauses on its own. Available where it is enabled for the channel.

      - `type: "always_awake"`

    - `BetaClaudeTagReplyModeThread object`

      Every new top-level message in the channel gets its own reply from Claude, in a thread under it. Available where it is enabled for the channel, and only once Claude has been used in the channel.

      - `type: "thread"`

#### Returns

- `BetaClaudeTagSlackWorkspace object`

  A Slack workspace the organization has connected, itself or through its Slack Enterprise Grid, with the settings it stores or, with `include_inherited`, the settings that apply in it.

  - `type: "slack_workspace"`

  - `id: string`

    The workspace's identifier. Starts with `slws_`. It does not change for as long as the workspace is set up. A workspace that is removed and set up again has a new one, and the old one keeps returning 404; look the workspace up by its Slack identifier for the new one.

  - `created_at: string`

    Time the workspace was set up, by whichever route. It does not change for as long as `id` does not.

    format: date-time

  - `settings: BetaClaudeTagSettings`

    What the workspace itself stores or, with `include_inherited`, what applies in it. `sources` says which.

    - `enabled: boolean or null`

      Whether Claude is on. The nearest settings level that sets it decides.

    - `environment_id: string or null`

      The environment Claude's sessions run in, starting with `env_`, or the identifier of a self-hosted runner pool, starting with `ccpool_`. The nearest settings level that sets it decides.

    - `guest_policy: BetaClaudeTagGuestPolicy or null`

      What Claude does in a channel while a Slack guest is in it. The nearest settings level that sets it decides.

      - `BetaClaudeTagGuestPolicyAllow object`

        Claude answers in the channel.

        - `type: "allow"`

      - `BetaClaudeTagGuestPolicyRestrict object`

        Claude does not answer in the channel.

        - `type: "restrict"`

      - `BetaClaudeTagGuestPolicyChannelOnly object`

        Claude answers with only the Bundles attached to the channel itself.

        - `type: "channel_only"`

    - `instructions: string or null`

      Instructions for Claude. Instructions add up: the text of every settings level that sets it is joined, broadest first.

    - `model: string or null`

      The model Claude uses: a model identifier or the name of a model line. The nearest settings level that sets it decides. When none does, Claude uses the product's default model.

    - `reply_mode: BetaClaudeTagReplyMode or null`

      How Claude takes part in the channel. Only a channel stores one, and no settings level passes one on, so it is always null on a workspace. Null on a channel means the channel stores none yet: Claude then follows the reply mode chosen in Slack, if one was, else `automatic`. A stored reply mode can be changed but never cleared.

      - `BetaClaudeTagReplyModeAutomatic object`

        Claude reads along and joins in when it can help, and pauses on its own in quiet or busy channels.

        - `type: "automatic"`

      - `BetaClaudeTagReplyModeMentionOnly object`

        Claude replies only when it is @-mentioned.

        - `type: "mention_only"`

      - `BetaClaudeTagReplyModeAlwaysAwake object`

        Like `automatic`, but Claude never pauses on its own. Available where it is enabled for the channel.

        - `type: "always_awake"`

      - `BetaClaudeTagReplyModeThread object`

        Every new top-level message in the channel gets its own reply from Claude, in a thread under it. Available where it is enabled for the channel, and only once Claude has been used in the channel.

        - `type: "thread"`

  - `slack: BetaClaudeTagSlackWorkspaceIdentifiers`

    Slack's own identifier for the workspace.

    - `workspace_id: string`

      Slack's identifier for the workspace, starting with `T`, such as `T0123ABCD`.

  - `sources: BetaClaudeTagSettingSources`

    For each setting, the settings level its value in `settings` comes from.

    - `enabled: BetaClaudeTagSettingSource or null`

      The settings level `enabled` comes from.

      - `BetaClaudeTagSlackChannelSettingSource object`

        The value comes from the addressed Slack channel itself.

        - `type: "slack_channel"`

        - `slack_channel_id: string`

          The channel's identifier, starting with `slch_`.

      - `BetaClaudeTagSlackWorkspaceSettingSource object`

        The value comes from a Slack workspace of the organization.

        - `type: "slack_workspace"`

        - `slack_workspace_id: string`

          The workspace's identifier, starting with `slws_`.

      - `BetaClaudeTagSlackParentChannelSettingSource object`

        The value comes from the channel that a code channel was started from. A parent channel contributes `instructions` and `environment_id` only.

        - `type: "slack_parent_channel"`

        - `slack_channel_id: string`

          The parent channel's identifier, starting with `slch_`.

      - `BetaClaudeTagSlackDefaultSettingSource object`

        The value comes from the organization's Slack defaults, which have no identifier.

        - `type: "slack_default"`

      - `BetaClaudeTagDefaultSettingSource object`

        No settings level sets a value, and the built-in default applies.

        - `type: "default"`

      - `BetaClaudeTagSlackGridChannelSettingSource object`

        The value comes from the addressed channel as it is set up under another workspace of its Enterprise Grid: a channel shared across the Grid keeps one Slack channel identifier in every workspace that sees it.

        - `type: "slack_grid_channel"`

        - `slack: BetaClaudeTagSlackChannelIdentifiers`

          Slack's own identifiers for the channel under that other workspace.

          - `channel_id: string`

            Slack's identifier for the channel, starting with `C` or `G`, such as `C0456EFGH`.

            minLength: 2, maxLength: 32

          - `workspace_id: string`

            Slack's identifier for the workspace the channel is in, starting with `T`, such as `T0123ABCD`.

            minLength: 2, maxLength: 32

    - `environment_id: BetaClaudeTagSettingSource or null`

      The settings level `environment_id` comes from.

    - `guest_policy: BetaClaudeTagSettingSource or null`

      The settings level `guest_policy` comes from.

    - `instructions: array of BetaClaudeTagSettingSource`

      Every settings level that contributes text to `instructions`, broadest first, in the order their text is joined. Empty when none does.

      - `BetaClaudeTagSlackChannelSettingSource object`

        The value comes from the addressed Slack channel itself.

      - `BetaClaudeTagSlackWorkspaceSettingSource object`

        The value comes from a Slack workspace of the organization.

      - `BetaClaudeTagSlackParentChannelSettingSource object`

        The value comes from the channel that a code channel was started from. A parent channel contributes `instructions` and `environment_id` only.

      - `BetaClaudeTagSlackDefaultSettingSource object`

        The value comes from the organization's Slack defaults, which have no identifier.

      - `BetaClaudeTagDefaultSettingSource object`

        No settings level sets a value, and the built-in default applies.

      - `BetaClaudeTagSlackGridChannelSettingSource object`

        The value comes from the addressed channel as it is set up under another workspace of its Enterprise Grid: a channel shared across the Grid keeps one Slack channel identifier in every workspace that sees it.

    - `model: BetaClaudeTagSettingSource or null`

      The settings level `model` comes from.

    - `reply_mode: BetaClaudeTagSettingSource or null`

      The settings level `reply_mode` comes from: the channel when it stores one. With `include_inherited=true` and no stored mode it is `default`.

  - `updated_at: string`

    Time Claude Tag's record of the workspace last changed. It moves on every change to a setting, and can also move when something no response holds changes, so a later value says to read the workspace again, not that a setting changed. Attaching or detaching a Bundle does not by itself move it.

    format: date-time

#### Errors

Any method can also return the general [HTTP errors](https://platform.claude.com/docs/en/api/errors?sdk=http).

Each code below is the value of `error.details.error_code` in the response body.

- `api_key_scope_missing` (HTTP status 403)

  The API key lacks the scope the request needs: `read:claude_tag` for a read, `write:claude_tag` for a change.

- `claude_tag_writes_not_enabled` (HTTP status 403)

  Changes through the Claude Tag API are not enabled for the organization.

- `compliance_configuration_restricted` (HTTP status 403)

  The organization's compliance configuration does not let Claude Tag store anything new.

- `organization_level_scoped_api_key_required` (HTTP status 403)

  The credential is not a scoped API key that is bound at the organization level.

- `environment_not_found` (HTTP status 404)

  `settings.environment_id` names no Environment within the organization's reach.

- `slack_channel_set_up_environment_not_found` (HTTP status 404)

  `settings.environment_id` names no Environment within the organization's reach, and the request had set the channel up by then. The channel stays set up with every setting unset.

- `slack_channel_set_up_settings_conflict` (HTTP status 409)

  The request set the channel up, and something else then changed the channel or removed it. Nothing of `settings` was stored.

#### Example

```bash
curl https://api.anthropic.com/v1/organizations/claude_tag/slack_workspaces/$ID \
    -H 'Content-Type: application/json' \
    -H 'anthropic-version: 2026-10-21' \
    -H 'anthropic-beta: experimental-claude-tag-2026-10-21' \
    -H "Authorization: Bearer $ANTHROPIC_API_KEY" \
    -d '{
          "settings": {
            "enabled": true,
            "instructions": "Keep replies short."
          }
        }'
```

##### Response (200)

```json
{
  "id": "id",
  "created_at": "2019-12-27T18:11:19.117Z",
  "settings": {
    "enabled": true,
    "environment_id": "environment_id",
    "guest_policy": {
      "type": "allow"
    },
    "instructions": "instructions",
    "model": "model",
    "reply_mode": {
      "type": "automatic"
    }
  },
  "slack": {
    "workspace_id": "workspace_id"
  },
  "sources": {
    "enabled": {
      "slack_channel_id": "slack_channel_id",
      "type": "slack_channel"
    },
    "environment_id": {
      "slack_channel_id": "slack_channel_id",
      "type": "slack_channel"
    },
    "guest_policy": {
      "slack_channel_id": "slack_channel_id",
      "type": "slack_channel"
    },
    "instructions": [
      {
        "slack_channel_id": "slack_channel_id",
        "type": "slack_channel"
      }
    ],
    "model": {
      "slack_channel_id": "slack_channel_id",
      "type": "slack_channel"
    },
    "reply_mode": {
      "slack_channel_id": "slack_channel_id",
      "type": "slack_channel"
    }
  },
  "type": "slack_workspace",
  "updated_at": "2019-12-27T18:11:19.117Z"
}
```

## Organization › Claude Tag › Bundles

### List Bundles

**GET** `/v1/organizations/claude_tag/bundles`

List the organization's Bundles, newest first by `created_at`. A Bundle that Claude Tag manages for itself is not listed.

#### Query parameters

- `limit: optional number`

  Number of items to return per page, between 1 and 100. Defaults to 20.

  format: int32, maximum: 100

- `page: optional string`

  Opaque cursor from a previous response's `next_page`.

#### Headers

- `"anthropic-version": optional string`

  The version of the Claude API you want to use.

  Read more about versioning and our version history [here](https://platform.claude.com/docs/en/api/versioning?sdk=http).

- `"anthropic-beta": optional array of AnthropicBeta`

  This endpoint is in beta: requests must send `experimental-claude-tag-2026-10-21` in this header.

  - `string`

  - `"computer-use-2024-10-22"`

  - `"computer-use-2025-01-24"`

  - `"output-128k-2025-02-19"`

  - `"mcp-client-2025-04-04"`

  - `"mcp-client-2025-11-20"`

  - `"dev-full-thinking-2025-05-14"`

  - `"interleaved-thinking-2025-05-14"`

  - `"code-execution-2025-05-22"`

  - `"context-1m-2025-08-07"`

  - `"context-management-2025-06-27"`

  - `"model-context-window-exceeded-2025-08-26"`

  - `"fast-mode-2026-02-01"`

  - `"output-300k-2026-03-24"`

  - `"user-profiles-2026-03-24"`

  - `"user-profiles-2026-08-18"`

  - `"user-profiles-2026-09-04"`

  - `"advisor-tool-2026-03-01"`

  - `"managed-agents-2026-04-01"`

  - `"dreaming-2026-04-21"`

  - `"thinking-token-count-2026-05-13"`

  - `"server-side-fallback-2026-06-01"`

  - `"server-side-fallback-2026-07-01"`

  - `"fallback-credit-2026-06-01"`

  - `"fallback-credit-2026-07-01"`

  - `"agent-memory-2026-07-22"`

  - `"mid-conversation-tool-changes-2026-07-01"`

  - `"compact-2026-01-12"`

  - `"computer-use-2025-11-24"`

  - `"mcp-tunnels-2026-06-22"`

  - `"structured-outputs-2025-11-13"`

  - `"task-budgets-2026-03-13"`

  - `"thinking-display-updates-2026-08-18"`

  - `"mid-conversation-output-config-2026-07-01"`

  - `"thinking-binding-controls-2026-08-01"`

  - `"mid-conversation-system-clear-at-2026-08-21"`

  - `"compact-2026-09-04"`

  - `"inline-tools-2026-09-15"`

  - `"mcp-client-2026-09-15"`

  - `"ce-plugins-2026-09-01"`

  - `"spend-limit-reads-2026-09-26"`

  - `"telemetry-destinations-2026-08-11"`

  - `"webhooks-2026-10-07"`

  - `"admin-user-sign-out-2026-10-08"`

  - `"message-threads-2026-08-12"`

  - `"analytics-usage-cost-2026-08-24"`

  - `"experimental-claude-tag-2026-10-21"`

  - `"admin-ip-allowlist-2026-10-22"`

  - `"ce-claude-code-managed-settings-2026-10-06"`

  - `"ce-connectors-2026-09-16"`

  - `"ce-project-tags-2026-10-09"`

  - `"efs-2026-10-01"`

  - `"google-managed-data-controls-2026-09-01"`

  - `"mcp-client-2026-11-21"`

  - `"platform-efs-attestation-2026-11-05"`

  - `"resumption-2026-10-08"`

  - `"thinking-display-titles-2026-12-01"`

  - `"user-profiles-billing-2026-10-01"`

#### Returns

- `data: array of BetaClaudeTagBundle`

  Bundles on this page, newest first.

  - `type: "bundle"`

  - `id: string`

    The Bundle's identifier. Starts with `capp_`.

  - `created_at: string`

    Time the Bundle was created.

    format: date-time

  - `description: string or null`

    What the Bundle is for. Null when it has none.

  - `display_name: string`

    The Bundle's name. Always set.

  - `instructions: string or null`

    Instructions for Claude, added to the instructions of every session that can use the Bundle. Null when it has none.

  - `updated_at: string`

    Time of the last change to the Bundle.

    format: date-time

- `next_page: string or null`

  Cursor for the next page. Null on the last page.

#### Errors

Any method can also return the general [HTTP errors](https://platform.claude.com/docs/en/api/errors?sdk=http).

Each code below is the value of `error.details.error_code` in the response body.

- `api_key_scope_missing` (HTTP status 403)

  The API key lacks the scope the request needs: `read:claude_tag` for a read, `write:claude_tag` for a change.

- `claude_tag_writes_not_enabled` (HTTP status 403)

  Changes through the Claude Tag API are not enabled for the organization.

- `compliance_configuration_restricted` (HTTP status 403)

  The organization's compliance configuration does not let Claude Tag store anything new.

- `organization_level_scoped_api_key_required` (HTTP status 403)

  The credential is not a scoped API key that is bound at the organization level.

#### Example

```bash
curl https://api.anthropic.com/v1/organizations/claude_tag/bundles \
    -H 'anthropic-version: 2026-10-21' \
    -H 'anthropic-beta: experimental-claude-tag-2026-10-21' \
    -H "Authorization: Bearer $ANTHROPIC_API_KEY"
```

##### Response (200)

```json
{
  "data": [
    {
      "id": "id",
      "created_at": "2019-12-27T18:11:19.117Z",
      "description": "description",
      "display_name": "display_name",
      "instructions": "instructions",
      "type": "bundle",
      "updated_at": "2019-12-27T18:11:19.117Z"
    }
  ],
  "next_page": "next_page"
}
```

### Create Bundle

**POST** `/v1/organizations/claude_tag/bundles`

Create a Bundle. The new Bundle grants nothing and is not attached to anything. Two Bundles can have the same `display_name`, so sending the request again creates a second Bundle. After a timeout or a 5xx error, wait briefly, then list the Bundles before you send the request again. The request returns 400 if the organization already has 400 or more Bundles.

#### Headers

- `"anthropic-version": optional string`

  The version of the Claude API you want to use.

  Read more about versioning and our version history [here](https://platform.claude.com/docs/en/api/versioning?sdk=http).

- `"anthropic-beta": optional array of AnthropicBeta`

  This endpoint is in beta: requests must send `experimental-claude-tag-2026-10-21` in this header.

  - `string`

  - `"computer-use-2024-10-22"`

  - `"computer-use-2025-01-24"`

  - `"output-128k-2025-02-19"`

  - `"mcp-client-2025-04-04"`

  - `"mcp-client-2025-11-20"`

  - `"dev-full-thinking-2025-05-14"`

  - `"interleaved-thinking-2025-05-14"`

  - `"code-execution-2025-05-22"`

  - `"context-1m-2025-08-07"`

  - `"context-management-2025-06-27"`

  - `"model-context-window-exceeded-2025-08-26"`

  - `"fast-mode-2026-02-01"`

  - `"output-300k-2026-03-24"`

  - `"user-profiles-2026-03-24"`

  - `"user-profiles-2026-08-18"`

  - `"user-profiles-2026-09-04"`

  - `"advisor-tool-2026-03-01"`

  - `"managed-agents-2026-04-01"`

  - `"dreaming-2026-04-21"`

  - `"thinking-token-count-2026-05-13"`

  - `"server-side-fallback-2026-06-01"`

  - `"server-side-fallback-2026-07-01"`

  - `"fallback-credit-2026-06-01"`

  - `"fallback-credit-2026-07-01"`

  - `"agent-memory-2026-07-22"`

  - `"mid-conversation-tool-changes-2026-07-01"`

  - `"compact-2026-01-12"`

  - `"computer-use-2025-11-24"`

  - `"mcp-tunnels-2026-06-22"`

  - `"structured-outputs-2025-11-13"`

  - `"task-budgets-2026-03-13"`

  - `"thinking-display-updates-2026-08-18"`

  - `"mid-conversation-output-config-2026-07-01"`

  - `"thinking-binding-controls-2026-08-01"`

  - `"mid-conversation-system-clear-at-2026-08-21"`

  - `"compact-2026-09-04"`

  - `"inline-tools-2026-09-15"`

  - `"mcp-client-2026-09-15"`

  - `"ce-plugins-2026-09-01"`

  - `"spend-limit-reads-2026-09-26"`

  - `"telemetry-destinations-2026-08-11"`

  - `"webhooks-2026-10-07"`

  - `"admin-user-sign-out-2026-10-08"`

  - `"message-threads-2026-08-12"`

  - `"analytics-usage-cost-2026-08-24"`

  - `"experimental-claude-tag-2026-10-21"`

  - `"admin-ip-allowlist-2026-10-22"`

  - `"ce-claude-code-managed-settings-2026-10-06"`

  - `"ce-connectors-2026-09-16"`

  - `"ce-project-tags-2026-10-09"`

  - `"efs-2026-10-01"`

  - `"google-managed-data-controls-2026-09-01"`

  - `"mcp-client-2026-11-21"`

  - `"platform-efs-attestation-2026-11-05"`

  - `"resumption-2026-10-08"`

  - `"thinking-display-titles-2026-12-01"`

  - `"user-profiles-billing-2026-10-01"`

#### Body parameters

- `display_name: string`

  The Bundle's name: a single line of up to 200 bytes (UTF-8) that is not blank. Another Bundle can have the same name.

- `description: optional string or null`

  What the Bundle is for, up to 2,000 bytes (UTF-8). Leading and trailing white space is removed. If null or blank, the Bundle has no description.

- `instructions: optional string or null`

  Instructions for Claude, up to 10,000 bytes (UTF-8), added to the instructions of every session that can use the Bundle. If null or empty, the Bundle has no instructions.

#### Returns

- `BetaClaudeTagBundle object`

  A named set of access that Claude can use in a Slack channel or a Slack workspace: connectors, Plugins, repositories, credentials, and domains. You can create and edit a Bundle in claude.ai or through this API. You can change its connectors or delete the Bundle only in claude.ai.

  - `type: "bundle"`

  - `id: string`

    The Bundle's identifier. Starts with `capp_`.

  - `created_at: string`

    Time the Bundle was created.

    format: date-time

  - `description: string or null`

    What the Bundle is for. Null when it has none.

  - `display_name: string`

    The Bundle's name. Always set.

  - `instructions: string or null`

    Instructions for Claude, added to the instructions of every session that can use the Bundle. Null when it has none.

  - `updated_at: string`

    Time of the last change to the Bundle.

    format: date-time

#### Errors

Any method can also return the general [HTTP errors](https://platform.claude.com/docs/en/api/errors?sdk=http).

Each code below is the value of `error.details.error_code` in the response body.

- `bundle_limit_exceeded` (HTTP status 400)

  The organization has reached the limit on Bundles.

- `cmek_not_ruled_out` (HTTP status 400)

  The request is not supported for an organization that may use customer-managed encryption keys.

- `cmek_operation_unsupported` (HTTP status 400)

  The request is not supported for an organization that uses customer-managed encryption keys.

- `api_key_scope_missing` (HTTP status 403)

  The API key lacks the scope the request needs: `read:claude_tag` for a read, `write:claude_tag` for a change.

- `claude_tag_writes_not_enabled` (HTTP status 403)

  Changes through the Claude Tag API are not enabled for the organization.

- `compliance_configuration_restricted` (HTTP status 403)

  The organization's compliance configuration does not let Claude Tag store anything new.

- `organization_level_scoped_api_key_required` (HTTP status 403)

  The credential is not a scoped API key that is bound at the organization level.

- `remote_sessions_not_enabled` (HTTP status 403)

  Remote sessions are not enabled for the organization.

#### Example

```bash
curl https://api.anthropic.com/v1/organizations/claude_tag/bundles \
    -H 'Content-Type: application/json' \
    -H 'anthropic-version: 2026-10-21' \
    -H 'anthropic-beta: experimental-claude-tag-2026-10-21' \
    -H "Authorization: Bearer $ANTHROPIC_API_KEY" \
    -d '{
          "display_name": "display_name"
        }'
```

##### Response (200)

```json
{
  "id": "id",
  "created_at": "2019-12-27T18:11:19.117Z",
  "description": "description",
  "display_name": "display_name",
  "instructions": "instructions",
  "type": "bundle",
  "updated_at": "2019-12-27T18:11:19.117Z"
}
```

### Get Bundle

**GET** `/v1/organizations/claude_tag/bundles/{bundle_id}`

Get one Bundle. What the Bundle grants is not returned. Get Bundle Plugins, Get Bundle Repositories, List Bundle Credentials, and List Bundle Domains return its Plugins, repositories, credentials (without any secret), and domains.

#### Path parameters

- `bundle_id: string`

  The Bundle's identifier, starting with `capp_`.

#### Headers

- `"anthropic-version": optional string`

  The version of the Claude API you want to use.

  Read more about versioning and our version history [here](https://platform.claude.com/docs/en/api/versioning?sdk=http).

- `"anthropic-beta": optional array of AnthropicBeta`

  This endpoint is in beta: requests must send `experimental-claude-tag-2026-10-21` in this header.

  - `string`

  - `"computer-use-2024-10-22"`

  - `"computer-use-2025-01-24"`

  - `"output-128k-2025-02-19"`

  - `"mcp-client-2025-04-04"`

  - `"mcp-client-2025-11-20"`

  - `"dev-full-thinking-2025-05-14"`

  - `"interleaved-thinking-2025-05-14"`

  - `"code-execution-2025-05-22"`

  - `"context-1m-2025-08-07"`

  - `"context-management-2025-06-27"`

  - `"model-context-window-exceeded-2025-08-26"`

  - `"fast-mode-2026-02-01"`

  - `"output-300k-2026-03-24"`

  - `"user-profiles-2026-03-24"`

  - `"user-profiles-2026-08-18"`

  - `"user-profiles-2026-09-04"`

  - `"advisor-tool-2026-03-01"`

  - `"managed-agents-2026-04-01"`

  - `"dreaming-2026-04-21"`

  - `"thinking-token-count-2026-05-13"`

  - `"server-side-fallback-2026-06-01"`

  - `"server-side-fallback-2026-07-01"`

  - `"fallback-credit-2026-06-01"`

  - `"fallback-credit-2026-07-01"`

  - `"agent-memory-2026-07-22"`

  - `"mid-conversation-tool-changes-2026-07-01"`

  - `"compact-2026-01-12"`

  - `"computer-use-2025-11-24"`

  - `"mcp-tunnels-2026-06-22"`

  - `"structured-outputs-2025-11-13"`

  - `"task-budgets-2026-03-13"`

  - `"thinking-display-updates-2026-08-18"`

  - `"mid-conversation-output-config-2026-07-01"`

  - `"thinking-binding-controls-2026-08-01"`

  - `"mid-conversation-system-clear-at-2026-08-21"`

  - `"compact-2026-09-04"`

  - `"inline-tools-2026-09-15"`

  - `"mcp-client-2026-09-15"`

  - `"ce-plugins-2026-09-01"`

  - `"spend-limit-reads-2026-09-26"`

  - `"telemetry-destinations-2026-08-11"`

  - `"webhooks-2026-10-07"`

  - `"admin-user-sign-out-2026-10-08"`

  - `"message-threads-2026-08-12"`

  - `"analytics-usage-cost-2026-08-24"`

  - `"experimental-claude-tag-2026-10-21"`

  - `"admin-ip-allowlist-2026-10-22"`

  - `"ce-claude-code-managed-settings-2026-10-06"`

  - `"ce-connectors-2026-09-16"`

  - `"ce-project-tags-2026-10-09"`

  - `"efs-2026-10-01"`

  - `"google-managed-data-controls-2026-09-01"`

  - `"mcp-client-2026-11-21"`

  - `"platform-efs-attestation-2026-11-05"`

  - `"resumption-2026-10-08"`

  - `"thinking-display-titles-2026-12-01"`

  - `"user-profiles-billing-2026-10-01"`

#### Returns

- `BetaClaudeTagBundle object`

  A named set of access that Claude can use in a Slack channel or a Slack workspace: connectors, Plugins, repositories, credentials, and domains. You can create and edit a Bundle in claude.ai or through this API. You can change its connectors or delete the Bundle only in claude.ai.

  - `type: "bundle"`

  - `id: string`

    The Bundle's identifier. Starts with `capp_`.

  - `created_at: string`

    Time the Bundle was created.

    format: date-time

  - `description: string or null`

    What the Bundle is for. Null when it has none.

  - `display_name: string`

    The Bundle's name. Always set.

  - `instructions: string or null`

    Instructions for Claude, added to the instructions of every session that can use the Bundle. Null when it has none.

  - `updated_at: string`

    Time of the last change to the Bundle.

    format: date-time

#### Errors

Any method can also return the general [HTTP errors](https://platform.claude.com/docs/en/api/errors?sdk=http).

Each code below is the value of `error.details.error_code` in the response body.

- `api_key_scope_missing` (HTTP status 403)

  The API key lacks the scope the request needs: `read:claude_tag` for a read, `write:claude_tag` for a change.

- `claude_tag_writes_not_enabled` (HTTP status 403)

  Changes through the Claude Tag API are not enabled for the organization.

- `compliance_configuration_restricted` (HTTP status 403)

  The organization's compliance configuration does not let Claude Tag store anything new.

- `organization_level_scoped_api_key_required` (HTTP status 403)

  The credential is not a scoped API key that is bound at the organization level.

#### Example

```bash
curl https://api.anthropic.com/v1/organizations/claude_tag/bundles/$BUNDLE_ID \
    -H 'anthropic-version: 2026-10-21' \
    -H 'anthropic-beta: experimental-claude-tag-2026-10-21' \
    -H "Authorization: Bearer $ANTHROPIC_API_KEY"
```

##### Response (200)

```json
{
  "id": "id",
  "created_at": "2019-12-27T18:11:19.117Z",
  "description": "description",
  "display_name": "display_name",
  "instructions": "instructions",
  "type": "bundle",
  "updated_at": "2019-12-27T18:11:19.117Z"
}
```

### Update Bundle

**POST** `/v1/organizations/claude_tag/bundles/{bundle_id}`

Change a Bundle's name, description, or instructions. The update is partial: a field left out is unchanged. To clear `description` or `instructions`, send null or an empty string. The later of two updates wins. Sessions that start after the change use the new instructions; sessions already running keep the ones they started with. Some Bundles are managed in claude.ai, and an update of one returns 400.

#### Path parameters

- `bundle_id: string`

  The Bundle's identifier, starting with `capp_`.

#### Headers

- `"anthropic-version": optional string`

  The version of the Claude API you want to use.

  Read more about versioning and our version history [here](https://platform.claude.com/docs/en/api/versioning?sdk=http).

- `"anthropic-beta": optional array of AnthropicBeta`

  This endpoint is in beta: requests must send `experimental-claude-tag-2026-10-21` in this header.

  - `string`

  - `"computer-use-2024-10-22"`

  - `"computer-use-2025-01-24"`

  - `"output-128k-2025-02-19"`

  - `"mcp-client-2025-04-04"`

  - `"mcp-client-2025-11-20"`

  - `"dev-full-thinking-2025-05-14"`

  - `"interleaved-thinking-2025-05-14"`

  - `"code-execution-2025-05-22"`

  - `"context-1m-2025-08-07"`

  - `"context-management-2025-06-27"`

  - `"model-context-window-exceeded-2025-08-26"`

  - `"fast-mode-2026-02-01"`

  - `"output-300k-2026-03-24"`

  - `"user-profiles-2026-03-24"`

  - `"user-profiles-2026-08-18"`

  - `"user-profiles-2026-09-04"`

  - `"advisor-tool-2026-03-01"`

  - `"managed-agents-2026-04-01"`

  - `"dreaming-2026-04-21"`

  - `"thinking-token-count-2026-05-13"`

  - `"server-side-fallback-2026-06-01"`

  - `"server-side-fallback-2026-07-01"`

  - `"fallback-credit-2026-06-01"`

  - `"fallback-credit-2026-07-01"`

  - `"agent-memory-2026-07-22"`

  - `"mid-conversation-tool-changes-2026-07-01"`

  - `"compact-2026-01-12"`

  - `"computer-use-2025-11-24"`

  - `"mcp-tunnels-2026-06-22"`

  - `"structured-outputs-2025-11-13"`

  - `"task-budgets-2026-03-13"`

  - `"thinking-display-updates-2026-08-18"`

  - `"mid-conversation-output-config-2026-07-01"`

  - `"thinking-binding-controls-2026-08-01"`

  - `"mid-conversation-system-clear-at-2026-08-21"`

  - `"compact-2026-09-04"`

  - `"inline-tools-2026-09-15"`

  - `"mcp-client-2026-09-15"`

  - `"ce-plugins-2026-09-01"`

  - `"spend-limit-reads-2026-09-26"`

  - `"telemetry-destinations-2026-08-11"`

  - `"webhooks-2026-10-07"`

  - `"admin-user-sign-out-2026-10-08"`

  - `"message-threads-2026-08-12"`

  - `"analytics-usage-cost-2026-08-24"`

  - `"experimental-claude-tag-2026-10-21"`

  - `"admin-ip-allowlist-2026-10-22"`

  - `"ce-claude-code-managed-settings-2026-10-06"`

  - `"ce-connectors-2026-09-16"`

  - `"ce-project-tags-2026-10-09"`

  - `"efs-2026-10-01"`

  - `"google-managed-data-controls-2026-09-01"`

  - `"mcp-client-2026-11-21"`

  - `"platform-efs-attestation-2026-11-05"`

  - `"resumption-2026-10-08"`

  - `"thinking-display-titles-2026-12-01"`

  - `"user-profiles-billing-2026-10-01"`

#### Body parameters

- `description: optional string or null`

  What the Bundle is for, up to 2,000 bytes (UTF-8). Leading and trailing white space is removed. Null or blank clears it.

- `display_name: optional string`

  The Bundle's name: a single line of up to 200 bytes (UTF-8) that is not blank. Another Bundle can have the same name.

- `instructions: optional string or null`

  Instructions for Claude, up to 10,000 bytes (UTF-8), added to the instructions of every session that can use the Bundle. Null or an empty string clears them.

#### Returns

- `BetaClaudeTagBundle object`

  A named set of access that Claude can use in a Slack channel or a Slack workspace: connectors, Plugins, repositories, credentials, and domains. You can create and edit a Bundle in claude.ai or through this API. You can change its connectors or delete the Bundle only in claude.ai.

  - `type: "bundle"`

  - `id: string`

    The Bundle's identifier. Starts with `capp_`.

  - `created_at: string`

    Time the Bundle was created.

    format: date-time

  - `description: string or null`

    What the Bundle is for. Null when it has none.

  - `display_name: string`

    The Bundle's name. Always set.

  - `instructions: string or null`

    Instructions for Claude, added to the instructions of every session that can use the Bundle. Null when it has none.

  - `updated_at: string`

    Time of the last change to the Bundle.

    format: date-time

#### Errors

Any method can also return the general [HTTP errors](https://platform.claude.com/docs/en/api/errors?sdk=http).

Each code below is the value of `error.details.error_code` in the response body.

- `bundle_attachment_not_supported` (HTTP status 400)

  The Bundle has an attachment this API does not support editing, so the Bundle can be changed only in claude.ai.

- `bundle_on_call` (HTTP status 400)

  This Bundle is managed in claude.ai and can't be changed through the API.

- `cmek_not_ruled_out` (HTTP status 400)

  The request is not supported for an organization that may use customer-managed encryption keys.

- `cmek_operation_unsupported` (HTTP status 400)

  The request is not supported for an organization that uses customer-managed encryption keys.

- `api_key_scope_missing` (HTTP status 403)

  The API key lacks the scope the request needs: `read:claude_tag` for a read, `write:claude_tag` for a change.

- `claude_tag_writes_not_enabled` (HTTP status 403)

  Changes through the Claude Tag API are not enabled for the organization.

- `compliance_configuration_restricted` (HTTP status 403)

  The organization's compliance configuration does not let Claude Tag store anything new.

- `organization_level_scoped_api_key_required` (HTTP status 403)

  The credential is not a scoped API key that is bound at the organization level.

- `remote_sessions_not_enabled` (HTTP status 403)

  Remote sessions are not enabled for the organization.

- `slack_channel_set_up_settings_conflict` (HTTP status 409)

  The request set the channel up, and something else then changed the channel or removed it. Nothing of `settings` was stored.

#### Example

```bash
curl https://api.anthropic.com/v1/organizations/claude_tag/bundles/$BUNDLE_ID \
    -H 'Content-Type: application/json' \
    -H 'anthropic-version: 2026-10-21' \
    -H 'anthropic-beta: experimental-claude-tag-2026-10-21' \
    -H "Authorization: Bearer $ANTHROPIC_API_KEY" \
    -d '{}'
```

##### Response (200)

```json
{
  "id": "id",
  "created_at": "2019-12-27T18:11:19.117Z",
  "description": "description",
  "display_name": "display_name",
  "instructions": "instructions",
  "type": "bundle",
  "updated_at": "2019-12-27T18:11:19.117Z"
}
```

## Organization › Claude Tag › Bundles › Plugins

### Get Bundle Plugins

**GET** `/v1/organizations/claude_tag/bundles/{bundle_id}/plugins`

Get the identifiers of the Plugins a Bundle holds.

#### Path parameters

- `bundle_id: string`

  The Bundle's identifier, starting with `capp_`.

#### Headers

- `"anthropic-version": optional string`

  The version of the Claude API you want to use.

  Read more about versioning and our version history [here](https://platform.claude.com/docs/en/api/versioning?sdk=http).

- `"anthropic-beta": optional array of AnthropicBeta`

  This endpoint is in beta: requests must send `experimental-claude-tag-2026-10-21` in this header.

  - `string`

  - `"computer-use-2024-10-22"`

  - `"computer-use-2025-01-24"`

  - `"output-128k-2025-02-19"`

  - `"mcp-client-2025-04-04"`

  - `"mcp-client-2025-11-20"`

  - `"dev-full-thinking-2025-05-14"`

  - `"interleaved-thinking-2025-05-14"`

  - `"code-execution-2025-05-22"`

  - `"context-1m-2025-08-07"`

  - `"context-management-2025-06-27"`

  - `"model-context-window-exceeded-2025-08-26"`

  - `"fast-mode-2026-02-01"`

  - `"output-300k-2026-03-24"`

  - `"user-profiles-2026-03-24"`

  - `"user-profiles-2026-08-18"`

  - `"user-profiles-2026-09-04"`

  - `"advisor-tool-2026-03-01"`

  - `"managed-agents-2026-04-01"`

  - `"dreaming-2026-04-21"`

  - `"thinking-token-count-2026-05-13"`

  - `"server-side-fallback-2026-06-01"`

  - `"server-side-fallback-2026-07-01"`

  - `"fallback-credit-2026-06-01"`

  - `"fallback-credit-2026-07-01"`

  - `"agent-memory-2026-07-22"`

  - `"mid-conversation-tool-changes-2026-07-01"`

  - `"compact-2026-01-12"`

  - `"computer-use-2025-11-24"`

  - `"mcp-tunnels-2026-06-22"`

  - `"structured-outputs-2025-11-13"`

  - `"task-budgets-2026-03-13"`

  - `"thinking-display-updates-2026-08-18"`

  - `"mid-conversation-output-config-2026-07-01"`

  - `"thinking-binding-controls-2026-08-01"`

  - `"mid-conversation-system-clear-at-2026-08-21"`

  - `"compact-2026-09-04"`

  - `"inline-tools-2026-09-15"`

  - `"mcp-client-2026-09-15"`

  - `"ce-plugins-2026-09-01"`

  - `"spend-limit-reads-2026-09-26"`

  - `"telemetry-destinations-2026-08-11"`

  - `"webhooks-2026-10-07"`

  - `"admin-user-sign-out-2026-10-08"`

  - `"message-threads-2026-08-12"`

  - `"analytics-usage-cost-2026-08-24"`

  - `"experimental-claude-tag-2026-10-21"`

  - `"admin-ip-allowlist-2026-10-22"`

  - `"ce-claude-code-managed-settings-2026-10-06"`

  - `"ce-connectors-2026-09-16"`

  - `"ce-project-tags-2026-10-09"`

  - `"efs-2026-10-01"`

  - `"google-managed-data-controls-2026-09-01"`

  - `"mcp-client-2026-11-21"`

  - `"platform-efs-attestation-2026-11-05"`

  - `"resumption-2026-10-08"`

  - `"thinking-display-titles-2026-12-01"`

  - `"user-profiles-billing-2026-10-01"`

#### Returns

- `BetaClaudeTagBundlePlugins object`

  The Plugins a Bundle holds, which load in the sessions that can use the Bundle.

  - `type: "bundle_plugins"`

  - `bundle_id: string`

    The Bundle's identifier. Starts with `capp_`.

  - `plugin_ids: array of string`

    The Plugins' identifiers, in the order the Bundle holds them. Each starts with `plugin_`, except that an entry added in claude.ai can have another form. Empty when it holds none.

#### Errors

Any method can also return the general [HTTP errors](https://platform.claude.com/docs/en/api/errors?sdk=http).

Each code below is the value of `error.details.error_code` in the response body.

- `api_key_scope_missing` (HTTP status 403)

  The API key lacks the scope the request needs: `read:claude_tag` for a read, `write:claude_tag` for a change.

- `claude_tag_writes_not_enabled` (HTTP status 403)

  Changes through the Claude Tag API are not enabled for the organization.

- `compliance_configuration_restricted` (HTTP status 403)

  The organization's compliance configuration does not let Claude Tag store anything new.

- `organization_level_scoped_api_key_required` (HTTP status 403)

  The credential is not a scoped API key that is bound at the organization level.

#### Example

```bash
curl https://api.anthropic.com/v1/organizations/claude_tag/bundles/$BUNDLE_ID/plugins \
    -H 'anthropic-version: 2026-10-21' \
    -H 'anthropic-beta: experimental-claude-tag-2026-10-21' \
    -H "Authorization: Bearer $ANTHROPIC_API_KEY"
```

##### Response (200)

```json
{
  "bundle_id": "capp_011CZkZjLP1cWxj5EtMmdgbq",
  "plugin_ids": [
    "plugin_01JyHfbRkZvD1gW7oTqXc3Ne"
  ],
  "type": "bundle_plugins"
}
```

### Update Bundle Plugins

**POST** `/v1/organizations/claude_tag/bundles/{bundle_id}/plugins`

Replace the Plugins a Bundle holds. `plugin_ids` replaces the whole list, null or an empty list clears it, and leaving it out changes nothing. Each Plugin the update adds must be available to the organization; one the Bundle already holds can always be kept. The later of two updates wins. Some Bundles are managed in claude.ai, and an update of one returns 400.

#### Path parameters

- `bundle_id: string`

  The Bundle's identifier, starting with `capp_`.

#### Headers

- `"anthropic-version": optional string`

  The version of the Claude API you want to use.

  Read more about versioning and our version history [here](https://platform.claude.com/docs/en/api/versioning?sdk=http).

- `"anthropic-beta": optional array of AnthropicBeta`

  This endpoint is in beta: requests must send `experimental-claude-tag-2026-10-21` in this header.

  - `string`

  - `"computer-use-2024-10-22"`

  - `"computer-use-2025-01-24"`

  - `"output-128k-2025-02-19"`

  - `"mcp-client-2025-04-04"`

  - `"mcp-client-2025-11-20"`

  - `"dev-full-thinking-2025-05-14"`

  - `"interleaved-thinking-2025-05-14"`

  - `"code-execution-2025-05-22"`

  - `"context-1m-2025-08-07"`

  - `"context-management-2025-06-27"`

  - `"model-context-window-exceeded-2025-08-26"`

  - `"fast-mode-2026-02-01"`

  - `"output-300k-2026-03-24"`

  - `"user-profiles-2026-03-24"`

  - `"user-profiles-2026-08-18"`

  - `"user-profiles-2026-09-04"`

  - `"advisor-tool-2026-03-01"`

  - `"managed-agents-2026-04-01"`

  - `"dreaming-2026-04-21"`

  - `"thinking-token-count-2026-05-13"`

  - `"server-side-fallback-2026-06-01"`

  - `"server-side-fallback-2026-07-01"`

  - `"fallback-credit-2026-06-01"`

  - `"fallback-credit-2026-07-01"`

  - `"agent-memory-2026-07-22"`

  - `"mid-conversation-tool-changes-2026-07-01"`

  - `"compact-2026-01-12"`

  - `"computer-use-2025-11-24"`

  - `"mcp-tunnels-2026-06-22"`

  - `"structured-outputs-2025-11-13"`

  - `"task-budgets-2026-03-13"`

  - `"thinking-display-updates-2026-08-18"`

  - `"mid-conversation-output-config-2026-07-01"`

  - `"thinking-binding-controls-2026-08-01"`

  - `"mid-conversation-system-clear-at-2026-08-21"`

  - `"compact-2026-09-04"`

  - `"inline-tools-2026-09-15"`

  - `"mcp-client-2026-09-15"`

  - `"ce-plugins-2026-09-01"`

  - `"spend-limit-reads-2026-09-26"`

  - `"telemetry-destinations-2026-08-11"`

  - `"webhooks-2026-10-07"`

  - `"admin-user-sign-out-2026-10-08"`

  - `"message-threads-2026-08-12"`

  - `"analytics-usage-cost-2026-08-24"`

  - `"experimental-claude-tag-2026-10-21"`

  - `"admin-ip-allowlist-2026-10-22"`

  - `"ce-claude-code-managed-settings-2026-10-06"`

  - `"ce-connectors-2026-09-16"`

  - `"ce-project-tags-2026-10-09"`

  - `"efs-2026-10-01"`

  - `"google-managed-data-controls-2026-09-01"`

  - `"mcp-client-2026-11-21"`

  - `"platform-efs-attestation-2026-11-05"`

  - `"resumption-2026-10-08"`

  - `"thinking-display-titles-2026-12-01"`

  - `"user-profiles-billing-2026-10-01"`

#### Body parameters

- `plugin_ids: optional array of string or null`

  The Plugins the Bundle is to hold, which replace the whole list. Each one the update adds is an identifier starting with `plugin_`, and entries the Bundle already holds can be sent back as they are. At most 200 distinct entries when the update adds one. Null or an empty list clears it.

#### Returns

- `BetaClaudeTagBundlePlugins object`

  The Plugins a Bundle holds, which load in the sessions that can use the Bundle.

  - `type: "bundle_plugins"`

  - `bundle_id: string`

    The Bundle's identifier. Starts with `capp_`.

  - `plugin_ids: array of string`

    The Plugins' identifiers, in the order the Bundle holds them. Each starts with `plugin_`, except that an entry added in claude.ai can have another form. Empty when it holds none.

#### Errors

Any method can also return the general [HTTP errors](https://platform.claude.com/docs/en/api/errors?sdk=http).

Each code below is the value of `error.details.error_code` in the response body.

- `bundle_attachment_not_supported` (HTTP status 400)

  The Bundle has an attachment this API does not support editing, so the Bundle can be changed only in claude.ai.

- `bundle_on_call` (HTTP status 400)

  This Bundle is managed in claude.ai and can't be changed through the API.

- `cmek_not_ruled_out` (HTTP status 400)

  The request is not supported for an organization that may use customer-managed encryption keys.

- `cmek_operation_unsupported` (HTTP status 400)

  The request is not supported for an organization that uses customer-managed encryption keys.

- `plugin_limit_exceeded` (HTTP status 400)

  The update adds an entry, and the list would hold more distinct entries than the limit.

- `plugin_not_available` (HTTP status 400)

  The update adds a Plugin that is not available to the organization.

- `api_key_scope_missing` (HTTP status 403)

  The API key lacks the scope the request needs: `read:claude_tag` for a read, `write:claude_tag` for a change.

- `claude_tag_writes_not_enabled` (HTTP status 403)

  Changes through the Claude Tag API are not enabled for the organization.

- `compliance_configuration_restricted` (HTTP status 403)

  The organization's compliance configuration does not let Claude Tag store anything new.

- `organization_level_scoped_api_key_required` (HTTP status 403)

  The credential is not a scoped API key that is bound at the organization level.

- `remote_sessions_not_enabled` (HTTP status 403)

  Remote sessions are not enabled for the organization.

- `slack_channel_set_up_settings_conflict` (HTTP status 409)

  The request set the channel up, and something else then changed the channel or removed it. Nothing of `settings` was stored.

#### Example

```bash
curl https://api.anthropic.com/v1/organizations/claude_tag/bundles/$BUNDLE_ID/plugins \
    -H 'Content-Type: application/json' \
    -H 'anthropic-version: 2026-10-21' \
    -H 'anthropic-beta: experimental-claude-tag-2026-10-21' \
    -H "Authorization: Bearer $ANTHROPIC_API_KEY" \
    -d '{
          "plugin_ids": [
            "plugin_01JyHfbRkZvD1gW7oTqXc3Ne"
          ]
        }'
```

##### Response (200)

```json
{
  "bundle_id": "capp_011CZkZjLP1cWxj5EtMmdgbq",
  "plugin_ids": [
    "plugin_01JyHfbRkZvD1gW7oTqXc3Ne"
  ],
  "type": "bundle_plugins"
}
```

## Organization › Claude Tag › Bundles › Repositories

### Get Bundle Repositories

**GET** `/v1/organizations/claude_tag/bundles/{bundle_id}/repositories`

Get the GitHub repositories a Bundle grants Claude write access or read-only access to, by their current names. Access to a personal account's repositories and access that Claude's GitHub App cannot use now are not returned.

#### Path parameters

- `bundle_id: string`

  The Bundle's identifier, starting with `capp_`.

#### Headers

- `"anthropic-version": optional string`

  The version of the Claude API you want to use.

  Read more about versioning and our version history [here](https://platform.claude.com/docs/en/api/versioning?sdk=http).

- `"anthropic-beta": optional array of AnthropicBeta`

  This endpoint is in beta: requests must send `experimental-claude-tag-2026-10-21` in this header.

  - `string`

  - `"computer-use-2024-10-22"`

  - `"computer-use-2025-01-24"`

  - `"output-128k-2025-02-19"`

  - `"mcp-client-2025-04-04"`

  - `"mcp-client-2025-11-20"`

  - `"dev-full-thinking-2025-05-14"`

  - `"interleaved-thinking-2025-05-14"`

  - `"code-execution-2025-05-22"`

  - `"context-1m-2025-08-07"`

  - `"context-management-2025-06-27"`

  - `"model-context-window-exceeded-2025-08-26"`

  - `"fast-mode-2026-02-01"`

  - `"output-300k-2026-03-24"`

  - `"user-profiles-2026-03-24"`

  - `"user-profiles-2026-08-18"`

  - `"user-profiles-2026-09-04"`

  - `"advisor-tool-2026-03-01"`

  - `"managed-agents-2026-04-01"`

  - `"dreaming-2026-04-21"`

  - `"thinking-token-count-2026-05-13"`

  - `"server-side-fallback-2026-06-01"`

  - `"server-side-fallback-2026-07-01"`

  - `"fallback-credit-2026-06-01"`

  - `"fallback-credit-2026-07-01"`

  - `"agent-memory-2026-07-22"`

  - `"mid-conversation-tool-changes-2026-07-01"`

  - `"compact-2026-01-12"`

  - `"computer-use-2025-11-24"`

  - `"mcp-tunnels-2026-06-22"`

  - `"structured-outputs-2025-11-13"`

  - `"task-budgets-2026-03-13"`

  - `"thinking-display-updates-2026-08-18"`

  - `"mid-conversation-output-config-2026-07-01"`

  - `"thinking-binding-controls-2026-08-01"`

  - `"mid-conversation-system-clear-at-2026-08-21"`

  - `"compact-2026-09-04"`

  - `"inline-tools-2026-09-15"`

  - `"mcp-client-2026-09-15"`

  - `"ce-plugins-2026-09-01"`

  - `"spend-limit-reads-2026-09-26"`

  - `"telemetry-destinations-2026-08-11"`

  - `"webhooks-2026-10-07"`

  - `"admin-user-sign-out-2026-10-08"`

  - `"message-threads-2026-08-12"`

  - `"analytics-usage-cost-2026-08-24"`

  - `"experimental-claude-tag-2026-10-21"`

  - `"admin-ip-allowlist-2026-10-22"`

  - `"ce-claude-code-managed-settings-2026-10-06"`

  - `"ce-connectors-2026-09-16"`

  - `"ce-project-tags-2026-10-09"`

  - `"efs-2026-10-01"`

  - `"google-managed-data-controls-2026-09-01"`

  - `"mcp-client-2026-11-21"`

  - `"platform-efs-attestation-2026-11-05"`

  - `"resumption-2026-10-08"`

  - `"thinking-display-titles-2026-12-01"`

  - `"user-profiles-billing-2026-10-01"`

#### Returns

- `BetaClaudeTagBundleRepositories object`

  The GitHub repositories a Bundle grants Claude write access or read-only access to.

  - `type: "bundle_repositories"`

  - `bundle_id: string`

    The Bundle's identifier, starting with `capp_`.

  - `read_only_repositories: array of string`

    The repositories with read-only access, spelled and sorted like `repositories`. A repository with write access is only in `repositories`.

  - `repositories: array of string`

    The repositories with write access. Entries of the form `owner/repo`, or `owner/*` for every repository Claude's GitHub App reaches in that GitHub organization, with `host/` in front on a GitHub Enterprise host. Each is spelled as GitHub spells it now, and the list is sorted by code point after lowercasing.

#### Errors

Any method can also return the general [HTTP errors](https://platform.claude.com/docs/en/api/errors?sdk=http).

Each code below is the value of `error.details.error_code` in the response body.

- `api_key_scope_missing` (HTTP status 403)

  The API key lacks the scope the request needs: `read:claude_tag` for a read, `write:claude_tag` for a change.

- `claude_tag_writes_not_enabled` (HTTP status 403)

  Changes through the Claude Tag API are not enabled for the organization.

- `compliance_configuration_restricted` (HTTP status 403)

  The organization's compliance configuration does not let Claude Tag store anything new.

- `organization_level_scoped_api_key_required` (HTTP status 403)

  The credential is not a scoped API key that is bound at the organization level.

#### Example

```bash
curl https://api.anthropic.com/v1/organizations/claude_tag/bundles/$BUNDLE_ID/repositories \
    -H 'anthropic-version: 2026-10-21' \
    -H 'anthropic-beta: experimental-claude-tag-2026-10-21' \
    -H "Authorization: Bearer $ANTHROPIC_API_KEY"
```

##### Response (200)

```json
{
  "bundle_id": "capp_011CZkZjLP1cWxj5EtMmdgbq",
  "read_only_repositories": [
    "acme/docs"
  ],
  "repositories": [
    "acme/api",
    "acme-labs/*"
  ],
  "type": "bundle_repositories"
}
```

### Update Bundle Repositories

**POST** `/v1/organizations/claude_tag/bundles/{bundle_id}/repositories`

Replace the GitHub repositories a Bundle grants Claude write access or read-only access to. A list left out is unchanged, and null or an empty list clears it. To move a repository from one list to the other, send both lists. An entry the list does not hold must be available to the organization. Access that a read does not return is left as it is, except that adding `owner/*` removes access to a repository that Claude's GitHub App no longer reaches in that GitHub organization. The later of two updates wins. Some Bundles are managed in claude.ai, and an update of one returns 400.

#### Path parameters

- `bundle_id: string`

  The Bundle's identifier, starting with `capp_`.

#### Headers

- `"anthropic-version": optional string`

  The version of the Claude API you want to use.

  Read more about versioning and our version history [here](https://platform.claude.com/docs/en/api/versioning?sdk=http).

- `"anthropic-beta": optional array of AnthropicBeta`

  This endpoint is in beta: requests must send `experimental-claude-tag-2026-10-21` in this header.

  - `string`

  - `"computer-use-2024-10-22"`

  - `"computer-use-2025-01-24"`

  - `"output-128k-2025-02-19"`

  - `"mcp-client-2025-04-04"`

  - `"mcp-client-2025-11-20"`

  - `"dev-full-thinking-2025-05-14"`

  - `"interleaved-thinking-2025-05-14"`

  - `"code-execution-2025-05-22"`

  - `"context-1m-2025-08-07"`

  - `"context-management-2025-06-27"`

  - `"model-context-window-exceeded-2025-08-26"`

  - `"fast-mode-2026-02-01"`

  - `"output-300k-2026-03-24"`

  - `"user-profiles-2026-03-24"`

  - `"user-profiles-2026-08-18"`

  - `"user-profiles-2026-09-04"`

  - `"advisor-tool-2026-03-01"`

  - `"managed-agents-2026-04-01"`

  - `"dreaming-2026-04-21"`

  - `"thinking-token-count-2026-05-13"`

  - `"server-side-fallback-2026-06-01"`

  - `"server-side-fallback-2026-07-01"`

  - `"fallback-credit-2026-06-01"`

  - `"fallback-credit-2026-07-01"`

  - `"agent-memory-2026-07-22"`

  - `"mid-conversation-tool-changes-2026-07-01"`

  - `"compact-2026-01-12"`

  - `"computer-use-2025-11-24"`

  - `"mcp-tunnels-2026-06-22"`

  - `"structured-outputs-2025-11-13"`

  - `"task-budgets-2026-03-13"`

  - `"thinking-display-updates-2026-08-18"`

  - `"mid-conversation-output-config-2026-07-01"`

  - `"thinking-binding-controls-2026-08-01"`

  - `"mid-conversation-system-clear-at-2026-08-21"`

  - `"compact-2026-09-04"`

  - `"inline-tools-2026-09-15"`

  - `"mcp-client-2026-09-15"`

  - `"ce-plugins-2026-09-01"`

  - `"spend-limit-reads-2026-09-26"`

  - `"telemetry-destinations-2026-08-11"`

  - `"webhooks-2026-10-07"`

  - `"admin-user-sign-out-2026-10-08"`

  - `"message-threads-2026-08-12"`

  - `"analytics-usage-cost-2026-08-24"`

  - `"experimental-claude-tag-2026-10-21"`

  - `"admin-ip-allowlist-2026-10-22"`

  - `"ce-claude-code-managed-settings-2026-10-06"`

  - `"ce-connectors-2026-09-16"`

  - `"ce-project-tags-2026-10-09"`

  - `"efs-2026-10-01"`

  - `"google-managed-data-controls-2026-09-01"`

  - `"mcp-client-2026-11-21"`

  - `"platform-efs-attestation-2026-11-05"`

  - `"resumption-2026-10-08"`

  - `"thinking-display-titles-2026-12-01"`

  - `"user-profiles-billing-2026-10-01"`

#### Body parameters

- `read_only_repositories: optional array of string or null`

  The whole list of repositories with read-only access. Each entry the update adds has the form `owner/repo`. Order and letter case are ignored. At most 1,000 distinct entries when the update adds one. Null or an empty list clears it.

- `repositories: optional array of string or null`

  The whole list, in the forms a read returns. Order and letter case are ignored. At most 1,000 distinct entries when the update adds one. Null or an empty list clears it.

#### Returns

- `BetaClaudeTagBundleRepositories object`

  The GitHub repositories a Bundle grants Claude write access or read-only access to.

  - `type: "bundle_repositories"`

  - `bundle_id: string`

    The Bundle's identifier, starting with `capp_`.

  - `read_only_repositories: array of string`

    The repositories with read-only access, spelled and sorted like `repositories`. A repository with write access is only in `repositories`.

  - `repositories: array of string`

    The repositories with write access. Entries of the form `owner/repo`, or `owner/*` for every repository Claude's GitHub App reaches in that GitHub organization, with `host/` in front on a GitHub Enterprise host. Each is spelled as GitHub spells it now, and the list is sorted by code point after lowercasing.

#### Errors

Any method can also return the general [HTTP errors](https://platform.claude.com/docs/en/api/errors?sdk=http).

Each code below is the value of `error.details.error_code` in the response body.

- `bundle_attachment_not_supported` (HTTP status 400)

  The Bundle has an attachment this API does not support editing, so the Bundle can be changed only in claude.ai.

- `bundle_on_call` (HTTP status 400)

  This Bundle is managed in claude.ai and can't be changed through the API.

- `cmek_not_ruled_out` (HTTP status 400)

  The request is not supported for an organization that may use customer-managed encryption keys.

- `cmek_operation_unsupported` (HTTP status 400)

  The request is not supported for an organization that uses customer-managed encryption keys.

- `repository_limit_exceeded` (HTTP status 400)

  The update adds an entry, and the request or the Bundle would hold more than the limit.

- `repository_not_available` (HTTP status 400)

  An added entry names nothing available to the organization.

- `repository_read_only` (HTTP status 400)

  An added entry of `repositories` would raise read-only access that the Bundle grants, and the request leaves `read_only_repositories` out.

- `repository_renamed` (HTTP status 400)

  An added entry is a former name of a repository that is available to the organization.

- `repository_writable` (HTTP status 400)

  An added entry of `read_only_repositories` names a repository that the Bundle grants write access to, and the request leaves `repositories` out.

- `api_key_scope_missing` (HTTP status 403)

  The API key lacks the scope the request needs: `read:claude_tag` for a read, `write:claude_tag` for a change.

- `claude_tag_writes_not_enabled` (HTTP status 403)

  Changes through the Claude Tag API are not enabled for the organization.

- `compliance_configuration_restricted` (HTTP status 403)

  The organization's compliance configuration does not let Claude Tag store anything new.

- `organization_level_scoped_api_key_required` (HTTP status 403)

  The credential is not a scoped API key that is bound at the organization level.

- `remote_sessions_not_enabled` (HTTP status 403)

  Remote sessions are not enabled for the organization.

- `slack_channel_set_up_settings_conflict` (HTTP status 409)

  The request set the channel up, and something else then changed the channel or removed it. Nothing of `settings` was stored.

#### Example

```bash
curl https://api.anthropic.com/v1/organizations/claude_tag/bundles/$BUNDLE_ID/repositories \
    -H 'Content-Type: application/json' \
    -H 'anthropic-version: 2026-10-21' \
    -H 'anthropic-beta: experimental-claude-tag-2026-10-21' \
    -H "Authorization: Bearer $ANTHROPIC_API_KEY" \
    -d '{
          "read_only_repositories": [
            "acme/docs"
          ],
          "repositories": [
            "acme/api",
            "acme-labs/*"
          ]
        }'
```

##### Response (200)

```json
{
  "bundle_id": "capp_011CZkZjLP1cWxj5EtMmdgbq",
  "read_only_repositories": [
    "acme/docs"
  ],
  "repositories": [
    "acme/api",
    "acme-labs/*"
  ],
  "type": "bundle_repositories"
}
```

## Organization › Claude Tag › Bundles › Credentials

### List Bundle Credentials

**GET** `/v1/organizations/claude_tag/bundles/{bundle_id}/credentials`

List the credentials a Bundle holds, newest first by `created_at`. No secret is returned.

#### Path parameters

- `bundle_id: string`

  The Bundle's identifier, starting with `capp_`.

#### Query parameters

- `limit: optional number`

  Number of items to return per page, between 1 and 100. Defaults to 20.

  format: int32, maximum: 100

- `page: optional string`

  Opaque cursor from a previous response's `next_page`.

#### Headers

- `"anthropic-version": optional string`

  The version of the Claude API you want to use.

  Read more about versioning and our version history [here](https://platform.claude.com/docs/en/api/versioning?sdk=http).

- `"anthropic-beta": optional array of AnthropicBeta`

  This endpoint is in beta: requests must send `experimental-claude-tag-2026-10-21` in this header.

  - `string`

  - `"computer-use-2024-10-22"`

  - `"computer-use-2025-01-24"`

  - `"output-128k-2025-02-19"`

  - `"mcp-client-2025-04-04"`

  - `"mcp-client-2025-11-20"`

  - `"dev-full-thinking-2025-05-14"`

  - `"interleaved-thinking-2025-05-14"`

  - `"code-execution-2025-05-22"`

  - `"context-1m-2025-08-07"`

  - `"context-management-2025-06-27"`

  - `"model-context-window-exceeded-2025-08-26"`

  - `"fast-mode-2026-02-01"`

  - `"output-300k-2026-03-24"`

  - `"user-profiles-2026-03-24"`

  - `"user-profiles-2026-08-18"`

  - `"user-profiles-2026-09-04"`

  - `"advisor-tool-2026-03-01"`

  - `"managed-agents-2026-04-01"`

  - `"dreaming-2026-04-21"`

  - `"thinking-token-count-2026-05-13"`

  - `"server-side-fallback-2026-06-01"`

  - `"server-side-fallback-2026-07-01"`

  - `"fallback-credit-2026-06-01"`

  - `"fallback-credit-2026-07-01"`

  - `"agent-memory-2026-07-22"`

  - `"mid-conversation-tool-changes-2026-07-01"`

  - `"compact-2026-01-12"`

  - `"computer-use-2025-11-24"`

  - `"mcp-tunnels-2026-06-22"`

  - `"structured-outputs-2025-11-13"`

  - `"task-budgets-2026-03-13"`

  - `"thinking-display-updates-2026-08-18"`

  - `"mid-conversation-output-config-2026-07-01"`

  - `"thinking-binding-controls-2026-08-01"`

  - `"mid-conversation-system-clear-at-2026-08-21"`

  - `"compact-2026-09-04"`

  - `"inline-tools-2026-09-15"`

  - `"mcp-client-2026-09-15"`

  - `"ce-plugins-2026-09-01"`

  - `"spend-limit-reads-2026-09-26"`

  - `"telemetry-destinations-2026-08-11"`

  - `"webhooks-2026-10-07"`

  - `"admin-user-sign-out-2026-10-08"`

  - `"message-threads-2026-08-12"`

  - `"analytics-usage-cost-2026-08-24"`

  - `"experimental-claude-tag-2026-10-21"`

  - `"admin-ip-allowlist-2026-10-22"`

  - `"ce-claude-code-managed-settings-2026-10-06"`

  - `"ce-connectors-2026-09-16"`

  - `"ce-project-tags-2026-10-09"`

  - `"efs-2026-10-01"`

  - `"google-managed-data-controls-2026-09-01"`

  - `"mcp-client-2026-11-21"`

  - `"platform-efs-attestation-2026-11-05"`

  - `"resumption-2026-10-08"`

  - `"thinking-display-titles-2026-12-01"`

  - `"user-profiles-billing-2026-10-01"`

#### Returns

- `data: array of BetaClaudeTagBundleCredential`

  Credentials on this page, newest first.

  - `type: "bundle_credential"`

  - `id: string`

    The credential's identifier. Starts with `apc_`.

  - `allowed_hosts: array of string`

    The hosts the credential is sent to. An entry is a hostname, or `*.` followed by a domain, which covers the hosts under that domain and not the domain itself. Never empty.

  - `auth: BetaClaudeTagBundleCredentialAuth`

    How the credential authenticates.

    - `BetaClaudeTagBundleCredentialBearerAuth object`

      The credential sends fixed headers.

      - `type: "bearer"`

      - `headers: array of BetaClaudeTagBundleCredentialHeader`

        The headers it sends. Their values are never returned.

        - `name: string`

          The header's name.

    - `BetaClaudeTagBundleCredentialBasicAuth object`

      The credential sends a username and password by HTTP Basic authentication. Neither is returned.

      - `type: "basic"`

    - `BetaClaudeTagBundleCredentialAnthropicOIDCAuth object`

      A credential of the type `anthropic_oidc`, which is managed in claude.ai.

      - `type: "anthropic_oidc"`

    - `BetaClaudeTagBundleCredentialAWSSigV4Auth object`

      A credential of the type `aws_sigv4`, which is managed in claude.ai.

      - `type: "aws_sigv4"`

    - `BetaClaudeTagBundleCredentialBodyParamAuth object`

      A credential of the type `body_param`, which is managed in claude.ai.

      - `type: "body_param"`

    - `BetaClaudeTagBundleCredentialGCPServiceAccountKeyAuth object`

      An access token that Claude Tag gets with a Google Cloud service-account key.

      - `type: "gcp_service_account_key"`

      - `scope: string`

        The scope of its access tokens.

      - `subject: string or null`

        The email address of the Google Workspace user it acts as. Null when it acts as the service account.

    - `BetaClaudeTagBundleCredentialMCPOAuthAuth object`

      A credential of the type `mcp_oauth`, which is managed in claude.ai.

      - `type: "mcp_oauth"`

    - `BetaClaudeTagBundleCredentialOAuth2AuthorizationCodeAuth object`

      A credential of the type `oauth2_authorization_code`, which is managed in claude.ai.

      - `type: "oauth2_authorization_code"`

    - `BetaClaudeTagBundleCredentialOAuth2ClientCredentialsAuth object`

      A credential of the type `oauth2_client_credentials`, which is managed in claude.ai.

      - `type: "oauth2_client_credentials"`

    - `BetaClaudeTagBundleCredentialOAuth2JWTBearerAuth object`

      An access token that Claude Tag gets with a signed JWT (RFC 7523).

      - `type: "oauth2_jwt_bearer"`

      - `audience: string`

        The JWT's `aud` claim.

      - `issuer: string`

        The JWT's `iss` claim.

      - `jwt_lifetime_seconds: number`

        How many seconds each JWT is valid.

        format: int32

      - `scope: string or null`

        The JWT's `scope` claim. Null when it has none.

      - `subject: string or null`

        The JWT's `sub` claim. Null when it has none.

      - `token_endpoint: string`

        The URL that exchanges the JWT for an access token.

    - `BetaClaudeTagBundleCredentialGCPIAPAuth object`

      A credential of the type `gcp_iap`, which is managed in claude.ai.

      - `type: "gcp_iap"`

  - `bundle_id: string`

    The Bundle's identifier. Starts with `capp_`.

  - `created_at: string`

    Time the credential was created.

    format: date-time

  - `display_name: string`

    The credential's name. Always set.

  - `last_used_at: string or null`

    Time the credential was last sent. Null when it never was. It can trail the last use.

    format: date-time

  - `path_prefixes: array of string or null`

    The starts of the paths the credential is sent to. Empty when every path is allowed. Null when `read_only` is true.

  - `read_only: boolean`

    True when this API cannot update or delete the credential. A person changes it in claude.ai.

  - `updated_at: string`

    Time of the last change to the credential.

    format: date-time

- `next_page: string or null`

  Cursor for the next page. Null on the last page.

#### Errors

Any method can also return the general [HTTP errors](https://platform.claude.com/docs/en/api/errors?sdk=http).

Each code below is the value of `error.details.error_code` in the response body.

- `api_key_scope_missing` (HTTP status 403)

  The API key lacks the scope the request needs: `read:claude_tag` for a read, `write:claude_tag` for a change.

- `claude_tag_writes_not_enabled` (HTTP status 403)

  Changes through the Claude Tag API are not enabled for the organization.

- `compliance_configuration_restricted` (HTTP status 403)

  The organization's compliance configuration does not let Claude Tag store anything new.

- `organization_level_scoped_api_key_required` (HTTP status 403)

  The credential is not a scoped API key that is bound at the organization level.

#### Example

```bash
curl https://api.anthropic.com/v1/organizations/claude_tag/bundles/$BUNDLE_ID/credentials \
    -H 'anthropic-version: 2026-10-21' \
    -H 'anthropic-beta: experimental-claude-tag-2026-10-21' \
    -H "Authorization: Bearer $ANTHROPIC_API_KEY"
```

##### Response (200)

```json
{
  "data": [
    {
      "id": "apc_01SvpyRQK3nN6eH9uhRA7n1q",
      "allowed_hosts": [
        "api.example.com"
      ],
      "auth": {
        "headers": [
          {
            "name": "Authorization"
          }
        ],
        "type": "bearer"
      },
      "bundle_id": "capp_011CZkZjLP1cWxj5EtMmdgbq",
      "created_at": "2026-12-09T18:00:00Z",
      "display_name": "Internal billing API",
      "last_used_at": null,
      "path_prefixes": [
        "/api/v1/"
      ],
      "read_only": false,
      "type": "bundle_credential",
      "updated_at": "2026-12-09T18:00:00Z"
    }
  ],
  "next_page": "next_page"
}
```

### Create Bundle Credential

**POST** `/v1/organizations/claude_tag/bundles/{bundle_id}/credentials`

Add a credential to a Bundle. Sessions that use the Bundle can then reach the credential's hosts and paths with any HTTP method. Claude Tag adds the credential to those requests. In an Anthropic-hosted environment, this does not apply to Claude's fetch tool or to API requests and Git operations on GitHub. The secret is not tried against the service, and no response returns it. The request can be sent again after a timeout or a 5xx: it returns 409 if the credential was stored.

#### Path parameters

- `bundle_id: string`

  The Bundle's identifier, starting with `capp_`.

#### Headers

- `"anthropic-version": optional string`

  The version of the Claude API you want to use.

  Read more about versioning and our version history [here](https://platform.claude.com/docs/en/api/versioning?sdk=http).

- `"anthropic-beta": optional array of AnthropicBeta`

  This endpoint is in beta: requests must send `experimental-claude-tag-2026-10-21` in this header.

  - `string`

  - `"computer-use-2024-10-22"`

  - `"computer-use-2025-01-24"`

  - `"output-128k-2025-02-19"`

  - `"mcp-client-2025-04-04"`

  - `"mcp-client-2025-11-20"`

  - `"dev-full-thinking-2025-05-14"`

  - `"interleaved-thinking-2025-05-14"`

  - `"code-execution-2025-05-22"`

  - `"context-1m-2025-08-07"`

  - `"context-management-2025-06-27"`

  - `"model-context-window-exceeded-2025-08-26"`

  - `"fast-mode-2026-02-01"`

  - `"output-300k-2026-03-24"`

  - `"user-profiles-2026-03-24"`

  - `"user-profiles-2026-08-18"`

  - `"user-profiles-2026-09-04"`

  - `"advisor-tool-2026-03-01"`

  - `"managed-agents-2026-04-01"`

  - `"dreaming-2026-04-21"`

  - `"thinking-token-count-2026-05-13"`

  - `"server-side-fallback-2026-06-01"`

  - `"server-side-fallback-2026-07-01"`

  - `"fallback-credit-2026-06-01"`

  - `"fallback-credit-2026-07-01"`

  - `"agent-memory-2026-07-22"`

  - `"mid-conversation-tool-changes-2026-07-01"`

  - `"compact-2026-01-12"`

  - `"computer-use-2025-11-24"`

  - `"mcp-tunnels-2026-06-22"`

  - `"structured-outputs-2025-11-13"`

  - `"task-budgets-2026-03-13"`

  - `"thinking-display-updates-2026-08-18"`

  - `"mid-conversation-output-config-2026-07-01"`

  - `"thinking-binding-controls-2026-08-01"`

  - `"mid-conversation-system-clear-at-2026-08-21"`

  - `"compact-2026-09-04"`

  - `"inline-tools-2026-09-15"`

  - `"mcp-client-2026-09-15"`

  - `"ce-plugins-2026-09-01"`

  - `"spend-limit-reads-2026-09-26"`

  - `"telemetry-destinations-2026-08-11"`

  - `"webhooks-2026-10-07"`

  - `"admin-user-sign-out-2026-10-08"`

  - `"message-threads-2026-08-12"`

  - `"analytics-usage-cost-2026-08-24"`

  - `"experimental-claude-tag-2026-10-21"`

  - `"admin-ip-allowlist-2026-10-22"`

  - `"ce-claude-code-managed-settings-2026-10-06"`

  - `"ce-connectors-2026-09-16"`

  - `"ce-project-tags-2026-10-09"`

  - `"efs-2026-10-01"`

  - `"google-managed-data-controls-2026-09-01"`

  - `"mcp-client-2026-11-21"`

  - `"platform-efs-attestation-2026-11-05"`

  - `"resumption-2026-10-08"`

  - `"thinking-display-titles-2026-12-01"`

  - `"user-profiles-billing-2026-10-01"`

#### Body parameters

- `allowed_hosts: array of string`

  The hosts to send the credential to. 1 to 100 entries. An entry is a hostname, or `*.` followed by a domain.

- `auth: BetaClaudeTagBundleCredentialAuthParam`

  How the credential authenticates.

  - `BetaClaudeTagBundleCredentialBearerAuthParam object`

    Send fixed headers. Each replaces a header of the same name that the session sent.

    - `type: "bearer"`

    - `headers: array of BetaClaudeTagBundleCredentialHeaderParam`

      The headers to send, 1 to 16.

      - `name: string`

        An HTTP header name, up to 128 bytes.

      - `value: string`

        The header's whole value, with any scheme, as in `Bearer sk_...`. Up to 8,192 bytes. Never returned.

  - `BetaClaudeTagBundleCredentialBasicAuthParam object`

    Send a username and password by HTTP Basic authentication.

    - `type: "basic"`

    - `password: string`

      The password, up to 8,192 bytes. It can be empty. Never returned.

    - `username: string`

      The username, 1 to 512 bytes. Never returned.

  - `BetaClaudeTagBundleCredentialGCPServiceAccountKeyAuthParam object`

    Send an access token that Claude Tag gets with a Google Cloud service-account key.

    - `type: "gcp_service_account_key"`

    - `key: string`

      The JSON key file of a Google Cloud service account. Never returned.

    - `scope: string`

      One or more OAuth scopes, separated by spaces.

    - `subject: optional string or null`

      The email address of the Google Workspace user to act as. Null acts as the service account.

  - `BetaClaudeTagBundleCredentialOAuth2JWTBearerAuthParam object`

    Send an access token that Claude Tag gets with a signed JWT (RFC 7523).

    - `type: "oauth2_jwt_bearer"`

    - `audience: string`

      The JWT's `aud` claim.

    - `issuer: string`

      The JWT's `iss` claim.

    - `private_key: string`

      An unencrypted RSA private key in PEM format. Never returned.

    - `token_endpoint: string`

      The HTTPS URL that exchanges the JWT for an access token.

    - `jwt_lifetime_seconds: optional number or null`

      How many seconds each JWT is valid, 1 to 3,600. Defaults to 300.

      format: int32

    - `scope: optional string or null`

      The JWT's `scope` claim. Null sends none.

    - `subject: optional string or null`

      The JWT's `sub` claim. Null sends none.

- `display_name: string`

  A single-line name, up to 255 characters.

- `path_prefixes: optional array of string or null`

  The starts of the paths to send the credential to. Up to 8 entries of up to 128 bytes, each starting with `/`. Null or an empty list allows every path.

#### Returns

- `BetaClaudeTagBundleCredential object`

  A secret a Bundle holds for an outside service. Claude Tag adds it to the requests that a session sends to that service, and does not give it to the session.

  - `type: "bundle_credential"`

  - `id: string`

    The credential's identifier. Starts with `apc_`.

  - `allowed_hosts: array of string`

    The hosts the credential is sent to. An entry is a hostname, or `*.` followed by a domain, which covers the hosts under that domain and not the domain itself. Never empty.

  - `auth: BetaClaudeTagBundleCredentialAuth`

    How the credential authenticates.

    - `BetaClaudeTagBundleCredentialBearerAuth object`

      The credential sends fixed headers.

      - `type: "bearer"`

      - `headers: array of BetaClaudeTagBundleCredentialHeader`

        The headers it sends. Their values are never returned.

        - `name: string`

          The header's name.

    - `BetaClaudeTagBundleCredentialBasicAuth object`

      The credential sends a username and password by HTTP Basic authentication. Neither is returned.

      - `type: "basic"`

    - `BetaClaudeTagBundleCredentialAnthropicOIDCAuth object`

      A credential of the type `anthropic_oidc`, which is managed in claude.ai.

      - `type: "anthropic_oidc"`

    - `BetaClaudeTagBundleCredentialAWSSigV4Auth object`

      A credential of the type `aws_sigv4`, which is managed in claude.ai.

      - `type: "aws_sigv4"`

    - `BetaClaudeTagBundleCredentialBodyParamAuth object`

      A credential of the type `body_param`, which is managed in claude.ai.

      - `type: "body_param"`

    - `BetaClaudeTagBundleCredentialGCPServiceAccountKeyAuth object`

      An access token that Claude Tag gets with a Google Cloud service-account key.

      - `type: "gcp_service_account_key"`

      - `scope: string`

        The scope of its access tokens.

      - `subject: string or null`

        The email address of the Google Workspace user it acts as. Null when it acts as the service account.

    - `BetaClaudeTagBundleCredentialMCPOAuthAuth object`

      A credential of the type `mcp_oauth`, which is managed in claude.ai.

      - `type: "mcp_oauth"`

    - `BetaClaudeTagBundleCredentialOAuth2AuthorizationCodeAuth object`

      A credential of the type `oauth2_authorization_code`, which is managed in claude.ai.

      - `type: "oauth2_authorization_code"`

    - `BetaClaudeTagBundleCredentialOAuth2ClientCredentialsAuth object`

      A credential of the type `oauth2_client_credentials`, which is managed in claude.ai.

      - `type: "oauth2_client_credentials"`

    - `BetaClaudeTagBundleCredentialOAuth2JWTBearerAuth object`

      An access token that Claude Tag gets with a signed JWT (RFC 7523).

      - `type: "oauth2_jwt_bearer"`

      - `audience: string`

        The JWT's `aud` claim.

      - `issuer: string`

        The JWT's `iss` claim.

      - `jwt_lifetime_seconds: number`

        How many seconds each JWT is valid.

        format: int32

      - `scope: string or null`

        The JWT's `scope` claim. Null when it has none.

      - `subject: string or null`

        The JWT's `sub` claim. Null when it has none.

      - `token_endpoint: string`

        The URL that exchanges the JWT for an access token.

    - `BetaClaudeTagBundleCredentialGCPIAPAuth object`

      A credential of the type `gcp_iap`, which is managed in claude.ai.

      - `type: "gcp_iap"`

  - `bundle_id: string`

    The Bundle's identifier. Starts with `capp_`.

  - `created_at: string`

    Time the credential was created.

    format: date-time

  - `display_name: string`

    The credential's name. Always set.

  - `last_used_at: string or null`

    Time the credential was last sent. Null when it never was. It can trail the last use.

    format: date-time

  - `path_prefixes: array of string or null`

    The starts of the paths the credential is sent to. Empty when every path is allowed. Null when `read_only` is true.

  - `read_only: boolean`

    True when this API cannot update or delete the credential. A person changes it in claude.ai.

  - `updated_at: string`

    Time of the last change to the credential.

    format: date-time

#### Errors

Any method can also return the general [HTTP errors](https://platform.claude.com/docs/en/api/errors?sdk=http).

Each code below is the value of `error.details.error_code` in the response body.

- `bundle_attachment_not_supported` (HTTP status 400)

  The Bundle has an attachment this API does not support editing, so the Bundle can be changed only in claude.ai.

- `bundle_on_call` (HTTP status 400)

  This Bundle is managed in claude.ai and can't be changed through the API.

- `cmek_not_ruled_out` (HTTP status 400)

  The request is not supported for an organization that may use customer-managed encryption keys.

- `cmek_operation_unsupported` (HTTP status 400)

  The request is not supported for an organization that uses customer-managed encryption keys.

- `credential_auth_required` (HTTP status 400)

  The update lets the credential match a request that it did not match before, or changes a setting in `auth`, and leaves the secret out.

- `credential_host_not_allowed` (HTTP status 400)

  The request includes a host that no credential may reach.

- `credential_host_restricted` (HTTP status 400)

  The organization has a network rule that blocks requests to a host in the request or requires approval for them.

- `credential_limit_exceeded` (HTTP status 400)

  The Bundle holds as many credentials as it can. Only a create returns this.

- `api_key_scope_missing` (HTTP status 403)

  The API key lacks the scope the request needs: `read:claude_tag` for a read, `write:claude_tag` for a change.

- `claude_tag_writes_not_enabled` (HTTP status 403)

  Changes through the Claude Tag API are not enabled for the organization.

- `compliance_configuration_restricted` (HTTP status 403)

  The organization's compliance configuration does not let Claude Tag store anything new.

- `organization_level_scoped_api_key_required` (HTTP status 403)

  The credential is not a scoped API key that is bound at the organization level.

- `remote_sessions_not_enabled` (HTTP status 403)

  Remote sessions are not enabled for the organization.

- `credential_already_exists` (HTTP status 409)

  Another credential of the Bundle has the same `allowed_hosts` and `path_prefixes`.

- `credential_host_in_use` (HTTP status 409)

  `allowed_hosts` covers a host that a read-only credential of the Bundle also covers.

#### Example

```bash
curl https://api.anthropic.com/v1/organizations/claude_tag/bundles/$BUNDLE_ID/credentials \
    -H 'Content-Type: application/json' \
    -H 'anthropic-version: 2026-10-21' \
    -H 'anthropic-beta: experimental-claude-tag-2026-10-21' \
    -H "Authorization: Bearer $ANTHROPIC_API_KEY" \
    -d '{
          "allowed_hosts": [
            "api.example.com"
          ],
          "auth": {
            "headers": [
              {
                "name": "Authorization",
                "value": "Bearer YOUR_TOKEN"
              }
            ],
            "type": "bearer"
          },
          "display_name": "Internal billing API"
        }'
```

##### Response (200)

```json
{
  "id": "apc_01SvpyRQK3nN6eH9uhRA7n1q",
  "allowed_hosts": [
    "api.example.com"
  ],
  "auth": {
    "headers": [
      {
        "name": "Authorization"
      }
    ],
    "type": "bearer"
  },
  "bundle_id": "capp_011CZkZjLP1cWxj5EtMmdgbq",
  "created_at": "2026-12-09T18:00:00Z",
  "display_name": "Internal billing API",
  "last_used_at": null,
  "path_prefixes": [
    "/api/v1/"
  ],
  "read_only": false,
  "type": "bundle_credential",
  "updated_at": "2026-12-09T18:00:00Z"
}
```

### Get Bundle Credential

**GET** `/v1/organizations/claude_tag/bundles/{bundle_id}/credentials/{credential_id}`

Get one credential of a Bundle. No secret is returned.

#### Path parameters

- `bundle_id: string`

  The Bundle's identifier, starting with `capp_`.

- `credential_id: string`

  The credential's identifier, starting with `apc_`.

#### Headers

- `"anthropic-version": optional string`

  The version of the Claude API you want to use.

  Read more about versioning and our version history [here](https://platform.claude.com/docs/en/api/versioning?sdk=http).

- `"anthropic-beta": optional array of AnthropicBeta`

  This endpoint is in beta: requests must send `experimental-claude-tag-2026-10-21` in this header.

  - `string`

  - `"computer-use-2024-10-22"`

  - `"computer-use-2025-01-24"`

  - `"output-128k-2025-02-19"`

  - `"mcp-client-2025-04-04"`

  - `"mcp-client-2025-11-20"`

  - `"dev-full-thinking-2025-05-14"`

  - `"interleaved-thinking-2025-05-14"`

  - `"code-execution-2025-05-22"`

  - `"context-1m-2025-08-07"`

  - `"context-management-2025-06-27"`

  - `"model-context-window-exceeded-2025-08-26"`

  - `"fast-mode-2026-02-01"`

  - `"output-300k-2026-03-24"`

  - `"user-profiles-2026-03-24"`

  - `"user-profiles-2026-08-18"`

  - `"user-profiles-2026-09-04"`

  - `"advisor-tool-2026-03-01"`

  - `"managed-agents-2026-04-01"`

  - `"dreaming-2026-04-21"`

  - `"thinking-token-count-2026-05-13"`

  - `"server-side-fallback-2026-06-01"`

  - `"server-side-fallback-2026-07-01"`

  - `"fallback-credit-2026-06-01"`

  - `"fallback-credit-2026-07-01"`

  - `"agent-memory-2026-07-22"`

  - `"mid-conversation-tool-changes-2026-07-01"`

  - `"compact-2026-01-12"`

  - `"computer-use-2025-11-24"`

  - `"mcp-tunnels-2026-06-22"`

  - `"structured-outputs-2025-11-13"`

  - `"task-budgets-2026-03-13"`

  - `"thinking-display-updates-2026-08-18"`

  - `"mid-conversation-output-config-2026-07-01"`

  - `"thinking-binding-controls-2026-08-01"`

  - `"mid-conversation-system-clear-at-2026-08-21"`

  - `"compact-2026-09-04"`

  - `"inline-tools-2026-09-15"`

  - `"mcp-client-2026-09-15"`

  - `"ce-plugins-2026-09-01"`

  - `"spend-limit-reads-2026-09-26"`

  - `"telemetry-destinations-2026-08-11"`

  - `"webhooks-2026-10-07"`

  - `"admin-user-sign-out-2026-10-08"`

  - `"message-threads-2026-08-12"`

  - `"analytics-usage-cost-2026-08-24"`

  - `"experimental-claude-tag-2026-10-21"`

  - `"admin-ip-allowlist-2026-10-22"`

  - `"ce-claude-code-managed-settings-2026-10-06"`

  - `"ce-connectors-2026-09-16"`

  - `"ce-project-tags-2026-10-09"`

  - `"efs-2026-10-01"`

  - `"google-managed-data-controls-2026-09-01"`

  - `"mcp-client-2026-11-21"`

  - `"platform-efs-attestation-2026-11-05"`

  - `"resumption-2026-10-08"`

  - `"thinking-display-titles-2026-12-01"`

  - `"user-profiles-billing-2026-10-01"`

#### Returns

- `BetaClaudeTagBundleCredential object`

  A secret a Bundle holds for an outside service. Claude Tag adds it to the requests that a session sends to that service, and does not give it to the session.

  - `type: "bundle_credential"`

  - `id: string`

    The credential's identifier. Starts with `apc_`.

  - `allowed_hosts: array of string`

    The hosts the credential is sent to. An entry is a hostname, or `*.` followed by a domain, which covers the hosts under that domain and not the domain itself. Never empty.

  - `auth: BetaClaudeTagBundleCredentialAuth`

    How the credential authenticates.

    - `BetaClaudeTagBundleCredentialBearerAuth object`

      The credential sends fixed headers.

      - `type: "bearer"`

      - `headers: array of BetaClaudeTagBundleCredentialHeader`

        The headers it sends. Their values are never returned.

        - `name: string`

          The header's name.

    - `BetaClaudeTagBundleCredentialBasicAuth object`

      The credential sends a username and password by HTTP Basic authentication. Neither is returned.

      - `type: "basic"`

    - `BetaClaudeTagBundleCredentialAnthropicOIDCAuth object`

      A credential of the type `anthropic_oidc`, which is managed in claude.ai.

      - `type: "anthropic_oidc"`

    - `BetaClaudeTagBundleCredentialAWSSigV4Auth object`

      A credential of the type `aws_sigv4`, which is managed in claude.ai.

      - `type: "aws_sigv4"`

    - `BetaClaudeTagBundleCredentialBodyParamAuth object`

      A credential of the type `body_param`, which is managed in claude.ai.

      - `type: "body_param"`

    - `BetaClaudeTagBundleCredentialGCPServiceAccountKeyAuth object`

      An access token that Claude Tag gets with a Google Cloud service-account key.

      - `type: "gcp_service_account_key"`

      - `scope: string`

        The scope of its access tokens.

      - `subject: string or null`

        The email address of the Google Workspace user it acts as. Null when it acts as the service account.

    - `BetaClaudeTagBundleCredentialMCPOAuthAuth object`

      A credential of the type `mcp_oauth`, which is managed in claude.ai.

      - `type: "mcp_oauth"`

    - `BetaClaudeTagBundleCredentialOAuth2AuthorizationCodeAuth object`

      A credential of the type `oauth2_authorization_code`, which is managed in claude.ai.

      - `type: "oauth2_authorization_code"`

    - `BetaClaudeTagBundleCredentialOAuth2ClientCredentialsAuth object`

      A credential of the type `oauth2_client_credentials`, which is managed in claude.ai.

      - `type: "oauth2_client_credentials"`

    - `BetaClaudeTagBundleCredentialOAuth2JWTBearerAuth object`

      An access token that Claude Tag gets with a signed JWT (RFC 7523).

      - `type: "oauth2_jwt_bearer"`

      - `audience: string`

        The JWT's `aud` claim.

      - `issuer: string`

        The JWT's `iss` claim.

      - `jwt_lifetime_seconds: number`

        How many seconds each JWT is valid.

        format: int32

      - `scope: string or null`

        The JWT's `scope` claim. Null when it has none.

      - `subject: string or null`

        The JWT's `sub` claim. Null when it has none.

      - `token_endpoint: string`

        The URL that exchanges the JWT for an access token.

    - `BetaClaudeTagBundleCredentialGCPIAPAuth object`

      A credential of the type `gcp_iap`, which is managed in claude.ai.

      - `type: "gcp_iap"`

  - `bundle_id: string`

    The Bundle's identifier. Starts with `capp_`.

  - `created_at: string`

    Time the credential was created.

    format: date-time

  - `display_name: string`

    The credential's name. Always set.

  - `last_used_at: string or null`

    Time the credential was last sent. Null when it never was. It can trail the last use.

    format: date-time

  - `path_prefixes: array of string or null`

    The starts of the paths the credential is sent to. Empty when every path is allowed. Null when `read_only` is true.

  - `read_only: boolean`

    True when this API cannot update or delete the credential. A person changes it in claude.ai.

  - `updated_at: string`

    Time of the last change to the credential.

    format: date-time

#### Errors

Any method can also return the general [HTTP errors](https://platform.claude.com/docs/en/api/errors?sdk=http).

Each code below is the value of `error.details.error_code` in the response body.

- `api_key_scope_missing` (HTTP status 403)

  The API key lacks the scope the request needs: `read:claude_tag` for a read, `write:claude_tag` for a change.

- `claude_tag_writes_not_enabled` (HTTP status 403)

  Changes through the Claude Tag API are not enabled for the organization.

- `compliance_configuration_restricted` (HTTP status 403)

  The organization's compliance configuration does not let Claude Tag store anything new.

- `organization_level_scoped_api_key_required` (HTTP status 403)

  The credential is not a scoped API key that is bound at the organization level.

#### Example

```bash
curl https://api.anthropic.com/v1/organizations/claude_tag/bundles/$BUNDLE_ID/credentials/$CREDENTIAL_ID \
    -H 'anthropic-version: 2026-10-21' \
    -H 'anthropic-beta: experimental-claude-tag-2026-10-21' \
    -H "Authorization: Bearer $ANTHROPIC_API_KEY"
```

##### Response (200)

```json
{
  "id": "apc_01SvpyRQK3nN6eH9uhRA7n1q",
  "allowed_hosts": [
    "api.example.com"
  ],
  "auth": {
    "headers": [
      {
        "name": "Authorization"
      }
    ],
    "type": "bearer"
  },
  "bundle_id": "capp_011CZkZjLP1cWxj5EtMmdgbq",
  "created_at": "2026-12-09T18:00:00Z",
  "display_name": "Internal billing API",
  "last_used_at": null,
  "path_prefixes": [
    "/api/v1/"
  ],
  "read_only": false,
  "type": "bundle_credential",
  "updated_at": "2026-12-09T18:00:00Z"
}
```

### Update Bundle Credential

**POST** `/v1/organizations/claude_tag/bundles/{bundle_id}/credentials/{credential_id}`

Change a credential of a Bundle. It keeps its identifier. If any field is refused, no field is stored. A field left out is unchanged. You must include the secret if the update lets the credential match requests that it did not match before or changes a setting in `auth`. A credential whose `read_only` is true is changed in claude.ai.

#### Path parameters

- `bundle_id: string`

  The Bundle's identifier, starting with `capp_`.

- `credential_id: string`

  The credential's identifier, starting with `apc_`.

#### Headers

- `"anthropic-version": optional string`

  The version of the Claude API you want to use.

  Read more about versioning and our version history [here](https://platform.claude.com/docs/en/api/versioning?sdk=http).

- `"anthropic-beta": optional array of AnthropicBeta`

  This endpoint is in beta: requests must send `experimental-claude-tag-2026-10-21` in this header.

  - `string`

  - `"computer-use-2024-10-22"`

  - `"computer-use-2025-01-24"`

  - `"output-128k-2025-02-19"`

  - `"mcp-client-2025-04-04"`

  - `"mcp-client-2025-11-20"`

  - `"dev-full-thinking-2025-05-14"`

  - `"interleaved-thinking-2025-05-14"`

  - `"code-execution-2025-05-22"`

  - `"context-1m-2025-08-07"`

  - `"context-management-2025-06-27"`

  - `"model-context-window-exceeded-2025-08-26"`

  - `"fast-mode-2026-02-01"`

  - `"output-300k-2026-03-24"`

  - `"user-profiles-2026-03-24"`

  - `"user-profiles-2026-08-18"`

  - `"user-profiles-2026-09-04"`

  - `"advisor-tool-2026-03-01"`

  - `"managed-agents-2026-04-01"`

  - `"dreaming-2026-04-21"`

  - `"thinking-token-count-2026-05-13"`

  - `"server-side-fallback-2026-06-01"`

  - `"server-side-fallback-2026-07-01"`

  - `"fallback-credit-2026-06-01"`

  - `"fallback-credit-2026-07-01"`

  - `"agent-memory-2026-07-22"`

  - `"mid-conversation-tool-changes-2026-07-01"`

  - `"compact-2026-01-12"`

  - `"computer-use-2025-11-24"`

  - `"mcp-tunnels-2026-06-22"`

  - `"structured-outputs-2025-11-13"`

  - `"task-budgets-2026-03-13"`

  - `"thinking-display-updates-2026-08-18"`

  - `"mid-conversation-output-config-2026-07-01"`

  - `"thinking-binding-controls-2026-08-01"`

  - `"mid-conversation-system-clear-at-2026-08-21"`

  - `"compact-2026-09-04"`

  - `"inline-tools-2026-09-15"`

  - `"mcp-client-2026-09-15"`

  - `"ce-plugins-2026-09-01"`

  - `"spend-limit-reads-2026-09-26"`

  - `"telemetry-destinations-2026-08-11"`

  - `"webhooks-2026-10-07"`

  - `"admin-user-sign-out-2026-10-08"`

  - `"message-threads-2026-08-12"`

  - `"analytics-usage-cost-2026-08-24"`

  - `"experimental-claude-tag-2026-10-21"`

  - `"admin-ip-allowlist-2026-10-22"`

  - `"ce-claude-code-managed-settings-2026-10-06"`

  - `"ce-connectors-2026-09-16"`

  - `"ce-project-tags-2026-10-09"`

  - `"efs-2026-10-01"`

  - `"google-managed-data-controls-2026-09-01"`

  - `"mcp-client-2026-11-21"`

  - `"platform-efs-attestation-2026-11-05"`

  - `"resumption-2026-10-08"`

  - `"thinking-display-titles-2026-12-01"`

  - `"user-profiles-billing-2026-10-01"`

#### Body parameters

- `allowed_hosts: optional array of string`

  The hosts to send the credential to, as the whole list. 1 to 100 entries. An entry is a hostname, or `*.` followed by a domain.

- `auth: optional BetaClaudeTagBundleCredentialAuthUpdate`

  How the credential authenticates. Its `type` must match the credential's. For `bearer` and `basic`, it replaces the whole object. For `gcp_service_account_key` and `oauth2_jwt_bearer`, a field left out is unchanged.

  - `BetaClaudeTagBundleCredentialBearerAuthParam object`

    Send fixed headers. Each replaces a header of the same name that the session sent.

    - `type: "bearer"`

    - `headers: array of BetaClaudeTagBundleCredentialHeaderParam`

      The headers to send, 1 to 16.

      - `name: string`

        An HTTP header name, up to 128 bytes.

      - `value: string`

        The header's whole value, with any scheme, as in `Bearer sk_...`. Up to 8,192 bytes. Never returned.

  - `BetaClaudeTagBundleCredentialBasicAuthParam object`

    Send a username and password by HTTP Basic authentication.

    - `type: "basic"`

    - `password: string`

      The password, up to 8,192 bytes. It can be empty. Never returned.

    - `username: string`

      The username, 1 to 512 bytes. Never returned.

  - `BetaClaudeTagBundleCredentialGCPServiceAccountKeyAuthUpdate object`

    Send an access token that Claude Tag gets with a Google Cloud service-account key. A field left out is unchanged.

    - `type: "gcp_service_account_key"`

    - `key: optional string`

      The JSON key file of a Google Cloud service account. Required when the update changes another field of `auth` or lets the credential match requests that it did not match before. Never returned.

    - `scope: optional string`

      One or more OAuth scopes, separated by spaces.

    - `subject: optional string or null`

      The email address of the Google Workspace user to act as. Null acts as the service account.

  - `BetaClaudeTagBundleCredentialOAuth2JWTBearerAuthUpdate object`

    Send an access token that Claude Tag gets with a signed JWT (RFC 7523). A field left out is unchanged.

    - `type: "oauth2_jwt_bearer"`

    - `audience: optional string`

      The JWT's `aud` claim.

    - `issuer: optional string`

      The JWT's `iss` claim.

    - `jwt_lifetime_seconds: optional number or null`

      How many seconds each JWT is valid, 1 to 3,600. Null resets it to 300.

      format: int32

    - `private_key: optional string`

      An unencrypted RSA private key in PEM format. Required when the update changes another field of `auth` or lets the credential match requests that it did not match before. A new key sent alone keeps the current `token_endpoint`, so check that URL first. Never returned.

    - `scope: optional string or null`

      The JWT's `scope` claim. Null sends none.

    - `subject: optional string or null`

      The JWT's `sub` claim. Null sends none.

    - `token_endpoint: optional string`

      The HTTPS URL that exchanges the JWT for an access token.

- `display_name: optional string`

  A single-line name, up to 255 characters.

- `path_prefixes: optional array of string or null`

  The starts of the paths to send the credential to, as the whole list. Up to 8 entries of up to 128 bytes, each starting with `/`. Null or an empty list allows every path.

#### Returns

- `BetaClaudeTagBundleCredential object`

  A secret a Bundle holds for an outside service. Claude Tag adds it to the requests that a session sends to that service, and does not give it to the session.

  - `type: "bundle_credential"`

  - `id: string`

    The credential's identifier. Starts with `apc_`.

  - `allowed_hosts: array of string`

    The hosts the credential is sent to. An entry is a hostname, or `*.` followed by a domain, which covers the hosts under that domain and not the domain itself. Never empty.

  - `auth: BetaClaudeTagBundleCredentialAuth`

    How the credential authenticates.

    - `BetaClaudeTagBundleCredentialBearerAuth object`

      The credential sends fixed headers.

      - `type: "bearer"`

      - `headers: array of BetaClaudeTagBundleCredentialHeader`

        The headers it sends. Their values are never returned.

        - `name: string`

          The header's name.

    - `BetaClaudeTagBundleCredentialBasicAuth object`

      The credential sends a username and password by HTTP Basic authentication. Neither is returned.

      - `type: "basic"`

    - `BetaClaudeTagBundleCredentialAnthropicOIDCAuth object`

      A credential of the type `anthropic_oidc`, which is managed in claude.ai.

      - `type: "anthropic_oidc"`

    - `BetaClaudeTagBundleCredentialAWSSigV4Auth object`

      A credential of the type `aws_sigv4`, which is managed in claude.ai.

      - `type: "aws_sigv4"`

    - `BetaClaudeTagBundleCredentialBodyParamAuth object`

      A credential of the type `body_param`, which is managed in claude.ai.

      - `type: "body_param"`

    - `BetaClaudeTagBundleCredentialGCPServiceAccountKeyAuth object`

      An access token that Claude Tag gets with a Google Cloud service-account key.

      - `type: "gcp_service_account_key"`

      - `scope: string`

        The scope of its access tokens.

      - `subject: string or null`

        The email address of the Google Workspace user it acts as. Null when it acts as the service account.

    - `BetaClaudeTagBundleCredentialMCPOAuthAuth object`

      A credential of the type `mcp_oauth`, which is managed in claude.ai.

      - `type: "mcp_oauth"`

    - `BetaClaudeTagBundleCredentialOAuth2AuthorizationCodeAuth object`

      A credential of the type `oauth2_authorization_code`, which is managed in claude.ai.

      - `type: "oauth2_authorization_code"`

    - `BetaClaudeTagBundleCredentialOAuth2ClientCredentialsAuth object`

      A credential of the type `oauth2_client_credentials`, which is managed in claude.ai.

      - `type: "oauth2_client_credentials"`

    - `BetaClaudeTagBundleCredentialOAuth2JWTBearerAuth object`

      An access token that Claude Tag gets with a signed JWT (RFC 7523).

      - `type: "oauth2_jwt_bearer"`

      - `audience: string`

        The JWT's `aud` claim.

      - `issuer: string`

        The JWT's `iss` claim.

      - `jwt_lifetime_seconds: number`

        How many seconds each JWT is valid.

        format: int32

      - `scope: string or null`

        The JWT's `scope` claim. Null when it has none.

      - `subject: string or null`

        The JWT's `sub` claim. Null when it has none.

      - `token_endpoint: string`

        The URL that exchanges the JWT for an access token.

    - `BetaClaudeTagBundleCredentialGCPIAPAuth object`

      A credential of the type `gcp_iap`, which is managed in claude.ai.

      - `type: "gcp_iap"`

  - `bundle_id: string`

    The Bundle's identifier. Starts with `capp_`.

  - `created_at: string`

    Time the credential was created.

    format: date-time

  - `display_name: string`

    The credential's name. Always set.

  - `last_used_at: string or null`

    Time the credential was last sent. Null when it never was. It can trail the last use.

    format: date-time

  - `path_prefixes: array of string or null`

    The starts of the paths the credential is sent to. Empty when every path is allowed. Null when `read_only` is true.

  - `read_only: boolean`

    True when this API cannot update or delete the credential. A person changes it in claude.ai.

  - `updated_at: string`

    Time of the last change to the credential.

    format: date-time

#### Errors

Any method can also return the general [HTTP errors](https://platform.claude.com/docs/en/api/errors?sdk=http).

Each code below is the value of `error.details.error_code` in the response body.

- `bundle_attachment_not_supported` (HTTP status 400)

  The Bundle has an attachment this API does not support editing, so the Bundle can be changed only in claude.ai.

- `bundle_on_call` (HTTP status 400)

  This Bundle is managed in claude.ai and can't be changed through the API.

- `cmek_not_ruled_out` (HTTP status 400)

  The request is not supported for an organization that may use customer-managed encryption keys.

- `cmek_operation_unsupported` (HTTP status 400)

  The request is not supported for an organization that uses customer-managed encryption keys.

- `credential_auth_required` (HTTP status 400)

  The update lets the credential match a request that it did not match before, or changes a setting in `auth`, and leaves the secret out.

- `credential_host_not_allowed` (HTTP status 400)

  The request includes a host that no credential may reach.

- `credential_host_restricted` (HTTP status 400)

  The organization has a network rule that blocks requests to a host in the request or requires approval for them.

- `credential_limit_exceeded` (HTTP status 400)

  The Bundle holds as many credentials as it can. Only a create returns this.

- `credential_read_only` (HTTP status 400)

  The credential is read-only: it is changed in claude.ai.

- `api_key_scope_missing` (HTTP status 403)

  The API key lacks the scope the request needs: `read:claude_tag` for a read, `write:claude_tag` for a change.

- `claude_tag_writes_not_enabled` (HTTP status 403)

  Changes through the Claude Tag API are not enabled for the organization.

- `compliance_configuration_restricted` (HTTP status 403)

  The organization's compliance configuration does not let Claude Tag store anything new.

- `organization_level_scoped_api_key_required` (HTTP status 403)

  The credential is not a scoped API key that is bound at the organization level.

- `remote_sessions_not_enabled` (HTTP status 403)

  Remote sessions are not enabled for the organization.

- `credential_already_exists` (HTTP status 409)

  Another credential of the Bundle has the same `allowed_hosts` and `path_prefixes`.

- `credential_host_in_use` (HTTP status 409)

  `allowed_hosts` covers a host that a read-only credential of the Bundle also covers.

- `slack_channel_set_up_settings_conflict` (HTTP status 409)

  The request set the channel up, and something else then changed the channel or removed it. Nothing of `settings` was stored.

#### Example

```bash
curl https://api.anthropic.com/v1/organizations/claude_tag/bundles/$BUNDLE_ID/credentials/$CREDENTIAL_ID \
    -H 'Content-Type: application/json' \
    -H 'anthropic-version: 2026-10-21' \
    -H 'anthropic-beta: experimental-claude-tag-2026-10-21' \
    -H "Authorization: Bearer $ANTHROPIC_API_KEY" \
    -d '{
          "display_name": "Internal billing API"
        }'
```

##### Response (200)

```json
{
  "id": "apc_01SvpyRQK3nN6eH9uhRA7n1q",
  "allowed_hosts": [
    "api.example.com"
  ],
  "auth": {
    "headers": [
      {
        "name": "Authorization"
      }
    ],
    "type": "bearer"
  },
  "bundle_id": "capp_011CZkZjLP1cWxj5EtMmdgbq",
  "created_at": "2026-12-09T18:00:00Z",
  "display_name": "Internal billing API",
  "last_used_at": null,
  "path_prefixes": [
    "/api/v1/"
  ],
  "read_only": false,
  "type": "bundle_credential",
  "updated_at": "2026-12-09T18:00:00Z"
}
```

### Delete Bundle Credential

**DELETE** `/v1/organizations/claude_tag/bundles/{bundle_id}/credentials/{credential_id}`

Delete a credential and the access to hosts that it gave. Claude Tag stops sending it within about a minute. This does not revoke the secret at the service. You cannot undo a deletion.

#### Path parameters

- `bundle_id: string`

  The Bundle's identifier, starting with `capp_`.

- `credential_id: string`

  The credential's identifier, starting with `apc_`.

#### Headers

- `"anthropic-version": optional string`

  The version of the Claude API you want to use.

  Read more about versioning and our version history [here](https://platform.claude.com/docs/en/api/versioning?sdk=http).

- `"anthropic-beta": optional array of AnthropicBeta`

  This endpoint is in beta: requests must send `experimental-claude-tag-2026-10-21` in this header.

  - `string`

  - `"computer-use-2024-10-22"`

  - `"computer-use-2025-01-24"`

  - `"output-128k-2025-02-19"`

  - `"mcp-client-2025-04-04"`

  - `"mcp-client-2025-11-20"`

  - `"dev-full-thinking-2025-05-14"`

  - `"interleaved-thinking-2025-05-14"`

  - `"code-execution-2025-05-22"`

  - `"context-1m-2025-08-07"`

  - `"context-management-2025-06-27"`

  - `"model-context-window-exceeded-2025-08-26"`

  - `"fast-mode-2026-02-01"`

  - `"output-300k-2026-03-24"`

  - `"user-profiles-2026-03-24"`

  - `"user-profiles-2026-08-18"`

  - `"user-profiles-2026-09-04"`

  - `"advisor-tool-2026-03-01"`

  - `"managed-agents-2026-04-01"`

  - `"dreaming-2026-04-21"`

  - `"thinking-token-count-2026-05-13"`

  - `"server-side-fallback-2026-06-01"`

  - `"server-side-fallback-2026-07-01"`

  - `"fallback-credit-2026-06-01"`

  - `"fallback-credit-2026-07-01"`

  - `"agent-memory-2026-07-22"`

  - `"mid-conversation-tool-changes-2026-07-01"`

  - `"compact-2026-01-12"`

  - `"computer-use-2025-11-24"`

  - `"mcp-tunnels-2026-06-22"`

  - `"structured-outputs-2025-11-13"`

  - `"task-budgets-2026-03-13"`

  - `"thinking-display-updates-2026-08-18"`

  - `"mid-conversation-output-config-2026-07-01"`

  - `"thinking-binding-controls-2026-08-01"`

  - `"mid-conversation-system-clear-at-2026-08-21"`

  - `"compact-2026-09-04"`

  - `"inline-tools-2026-09-15"`

  - `"mcp-client-2026-09-15"`

  - `"ce-plugins-2026-09-01"`

  - `"spend-limit-reads-2026-09-26"`

  - `"telemetry-destinations-2026-08-11"`

  - `"webhooks-2026-10-07"`

  - `"admin-user-sign-out-2026-10-08"`

  - `"message-threads-2026-08-12"`

  - `"analytics-usage-cost-2026-08-24"`

  - `"experimental-claude-tag-2026-10-21"`

  - `"admin-ip-allowlist-2026-10-22"`

  - `"ce-claude-code-managed-settings-2026-10-06"`

  - `"ce-connectors-2026-09-16"`

  - `"ce-project-tags-2026-10-09"`

  - `"efs-2026-10-01"`

  - `"google-managed-data-controls-2026-09-01"`

  - `"mcp-client-2026-11-21"`

  - `"platform-efs-attestation-2026-11-05"`

  - `"resumption-2026-10-08"`

  - `"thinking-display-titles-2026-12-01"`

  - `"user-profiles-billing-2026-10-01"`

#### Returns

- `BetaClaudeTagDeletedBundleCredential object`

  Confirms that a credential was deleted.

  - `type: "bundle_credential_deleted"`

  - `bundle_credential_id: string`

    The identifier the credential had.

#### Errors

Any method can also return the general [HTTP errors](https://platform.claude.com/docs/en/api/errors?sdk=http).

Each code below is the value of `error.details.error_code` in the response body.

- `bundle_attachment_not_supported` (HTTP status 400)

  The Bundle has an attachment this API does not support editing, so the Bundle can be changed only in claude.ai.

- `bundle_on_call` (HTTP status 400)

  This Bundle is managed in claude.ai and can't be changed through the API.

- `credential_read_only` (HTTP status 400)

  The credential is read-only: it is changed in claude.ai.

- `api_key_scope_missing` (HTTP status 403)

  The API key lacks the scope the request needs: `read:claude_tag` for a read, `write:claude_tag` for a change.

- `claude_tag_credentials_not_enabled` (HTTP status 403)

  Bundle Credentials are not enabled for the organization. An organization owner can delete the credential in claude.ai.

- `claude_tag_writes_not_enabled` (HTTP status 403)

  Changes through the Claude Tag API are not enabled for the organization.

- `compliance_configuration_restricted` (HTTP status 403)

  The organization's compliance configuration does not let Claude Tag store anything new.

- `organization_level_scoped_api_key_required` (HTTP status 403)

  The credential is not a scoped API key that is bound at the organization level.

- `slack_channel_set_up_settings_conflict` (HTTP status 409)

  The request set the channel up, and something else then changed the channel or removed it. Nothing of `settings` was stored.

#### Example

```bash
curl https://api.anthropic.com/v1/organizations/claude_tag/bundles/$BUNDLE_ID/credentials/$CREDENTIAL_ID \
    -X DELETE \
    -H 'anthropic-version: 2026-10-21' \
    -H 'anthropic-beta: experimental-claude-tag-2026-10-21' \
    -H "Authorization: Bearer $ANTHROPIC_API_KEY"
```

##### Response (200)

```json
{
  "bundle_credential_id": "bundle_credential_id",
  "type": "bundle_credential_deleted"
}
```

## Organization › Claude Tag › Bundles › Domains

### List Bundle Domains

**GET** `/v1/organizations/claude_tag/bundles/{bundle_id}/domains`

List the hosts that a Bundle allows or blocks, newest first by `created_at`.

#### Path parameters

- `bundle_id: string`

  The Bundle's identifier, starting with `capp_`.

#### Query parameters

- `limit: optional number`

  Number of items to return per page, between 1 and 100. Defaults to 20.

  format: int32, maximum: 100

- `page: optional string`

  Opaque cursor from a previous response's `next_page`.

#### Headers

- `"anthropic-version": optional string`

  The version of the Claude API you want to use.

  Read more about versioning and our version history [here](https://platform.claude.com/docs/en/api/versioning?sdk=http).

- `"anthropic-beta": optional array of AnthropicBeta`

  This endpoint is in beta: requests must send `experimental-claude-tag-2026-10-21` in this header.

  - `string`

  - `"computer-use-2024-10-22"`

  - `"computer-use-2025-01-24"`

  - `"output-128k-2025-02-19"`

  - `"mcp-client-2025-04-04"`

  - `"mcp-client-2025-11-20"`

  - `"dev-full-thinking-2025-05-14"`

  - `"interleaved-thinking-2025-05-14"`

  - `"code-execution-2025-05-22"`

  - `"context-1m-2025-08-07"`

  - `"context-management-2025-06-27"`

  - `"model-context-window-exceeded-2025-08-26"`

  - `"fast-mode-2026-02-01"`

  - `"output-300k-2026-03-24"`

  - `"user-profiles-2026-03-24"`

  - `"user-profiles-2026-08-18"`

  - `"user-profiles-2026-09-04"`

  - `"advisor-tool-2026-03-01"`

  - `"managed-agents-2026-04-01"`

  - `"dreaming-2026-04-21"`

  - `"thinking-token-count-2026-05-13"`

  - `"server-side-fallback-2026-06-01"`

  - `"server-side-fallback-2026-07-01"`

  - `"fallback-credit-2026-06-01"`

  - `"fallback-credit-2026-07-01"`

  - `"agent-memory-2026-07-22"`

  - `"mid-conversation-tool-changes-2026-07-01"`

  - `"compact-2026-01-12"`

  - `"computer-use-2025-11-24"`

  - `"mcp-tunnels-2026-06-22"`

  - `"structured-outputs-2025-11-13"`

  - `"task-budgets-2026-03-13"`

  - `"thinking-display-updates-2026-08-18"`

  - `"mid-conversation-output-config-2026-07-01"`

  - `"thinking-binding-controls-2026-08-01"`

  - `"mid-conversation-system-clear-at-2026-08-21"`

  - `"compact-2026-09-04"`

  - `"inline-tools-2026-09-15"`

  - `"mcp-client-2026-09-15"`

  - `"ce-plugins-2026-09-01"`

  - `"spend-limit-reads-2026-09-26"`

  - `"telemetry-destinations-2026-08-11"`

  - `"webhooks-2026-10-07"`

  - `"admin-user-sign-out-2026-10-08"`

  - `"message-threads-2026-08-12"`

  - `"analytics-usage-cost-2026-08-24"`

  - `"experimental-claude-tag-2026-10-21"`

  - `"admin-ip-allowlist-2026-10-22"`

  - `"ce-claude-code-managed-settings-2026-10-06"`

  - `"ce-connectors-2026-09-16"`

  - `"ce-project-tags-2026-10-09"`

  - `"efs-2026-10-01"`

  - `"google-managed-data-controls-2026-09-01"`

  - `"mcp-client-2026-11-21"`

  - `"platform-efs-attestation-2026-11-05"`

  - `"resumption-2026-10-08"`

  - `"thinking-display-titles-2026-12-01"`

  - `"user-profiles-billing-2026-10-01"`

#### Returns

- `data: array of BetaClaudeTagBundleDomain`

  Bundle Domains on this page, newest first.

  - `type: "bundle_domain"`

  - `id: string`

    The Bundle Domain's identifier. Starts with `apr_`.

  - `action: BetaClaudeTagBundleDomainAction`

    What happens to those requests.

    - `BetaClaudeTagBundleDomainAllow object`

      Let the requests through.

      - `type: "allow"`

    - `BetaClaudeTagBundleDomainBlock object`

      Refuse the requests.

      - `type: "block"`

  - `bundle_id: string`

    The Bundle's identifier. Starts with `capp_`.

  - `created_at: string`

    Time the Bundle Domain was created.

    format: date-time

  - `match: BetaClaudeTagBundleDomainMatch`

    The requests it covers.

    - `condition: string or null`

      A CEL expression that the requests also fit. Null when there is none. This API cannot set it.

    - `hosts: array of string`

      The hosts. An entry is a hostname, or `*.` followed by a domain, which covers the hosts under that domain and not the domain itself. `["*"]` covers every host. Never empty.

    - `methods: array of BetaClaudeTagBundleDomainMethod or null`

      The HTTP methods. Null for every method.

      - `"GET"`

      - `"HEAD"`

      - `"POST"`

      - `"PUT"`

      - `"PATCH"`

      - `"DELETE"`

      - `"OPTIONS"`

    - `path_patterns: array of string or null`

      RE2 regular expressions for the paths. Null for every path.

    - `ports: array of number or null`

      The ports. Null for every port.

  - `read_only: boolean`

    True when this API cannot update or delete the Bundle Domain.

  - `updated_at: string`

    Time of the last change to the Bundle Domain.

    format: date-time

- `next_page: string or null`

  Cursor for the next page. Null on the last page.

#### Errors

Any method can also return the general [HTTP errors](https://platform.claude.com/docs/en/api/errors?sdk=http).

Each code below is the value of `error.details.error_code` in the response body.

- `api_key_scope_missing` (HTTP status 403)

  The API key lacks the scope the request needs: `read:claude_tag` for a read, `write:claude_tag` for a change.

- `claude_tag_writes_not_enabled` (HTTP status 403)

  Changes through the Claude Tag API are not enabled for the organization.

- `compliance_configuration_restricted` (HTTP status 403)

  The organization's compliance configuration does not let Claude Tag store anything new.

- `organization_level_scoped_api_key_required` (HTTP status 403)

  The credential is not a scoped API key that is bound at the organization level.

#### Example

```bash
curl https://api.anthropic.com/v1/organizations/claude_tag/bundles/$BUNDLE_ID/domains \
    -H 'anthropic-version: 2026-10-21' \
    -H 'anthropic-beta: experimental-claude-tag-2026-10-21' \
    -H "Authorization: Bearer $ANTHROPIC_API_KEY"
```

##### Response (200)

```json
{
  "data": [
    {
      "id": "apr_01SvpyRQK3nN6eH9uhRA7n1q",
      "action": {
        "type": "allow"
      },
      "bundle_id": "capp_011CZkZjLP1cWxj5EtMmdgbq",
      "created_at": "2026-12-01T17:00:00Z",
      "match": {
        "condition": null,
        "hosts": [
          "example.com"
        ],
        "methods": [
          "GET",
          "HEAD",
          "OPTIONS"
        ],
        "path_patterns": [
          "^/docs(/|$)"
        ],
        "ports": [
          443
        ]
      },
      "read_only": false,
      "type": "bundle_domain",
      "updated_at": "2026-12-01T17:00:00Z"
    }
  ],
  "next_page": "next_page"
}
```

### Create Bundle Domain

**POST** `/v1/organizations/claude_tag/bundles/{bundle_id}/domains`

Allow or block requests in the sessions that can use a Bundle. In an Anthropic-hosted environment, this does not apply to Claude's fetch tool or to API requests and Git operations on GitHub. A Bundle attached closer to the channel can override a block. Allowing a named host covers only `GET`, `HEAD`, and `OPTIONS` by default and stops other methods that only the environment allowed. The request can be sent again after a timeout or a 5xx: it returns 409 if the Bundle Domain was stored.

#### Path parameters

- `bundle_id: string`

  The Bundle's identifier, starting with `capp_`.

#### Headers

- `"anthropic-version": optional string`

  The version of the Claude API you want to use.

  Read more about versioning and our version history [here](https://platform.claude.com/docs/en/api/versioning?sdk=http).

- `"anthropic-beta": optional array of AnthropicBeta`

  This endpoint is in beta: requests must send `experimental-claude-tag-2026-10-21` in this header.

  - `string`

  - `"computer-use-2024-10-22"`

  - `"computer-use-2025-01-24"`

  - `"output-128k-2025-02-19"`

  - `"mcp-client-2025-04-04"`

  - `"mcp-client-2025-11-20"`

  - `"dev-full-thinking-2025-05-14"`

  - `"interleaved-thinking-2025-05-14"`

  - `"code-execution-2025-05-22"`

  - `"context-1m-2025-08-07"`

  - `"context-management-2025-06-27"`

  - `"model-context-window-exceeded-2025-08-26"`

  - `"fast-mode-2026-02-01"`

  - `"output-300k-2026-03-24"`

  - `"user-profiles-2026-03-24"`

  - `"user-profiles-2026-08-18"`

  - `"user-profiles-2026-09-04"`

  - `"advisor-tool-2026-03-01"`

  - `"managed-agents-2026-04-01"`

  - `"dreaming-2026-04-21"`

  - `"thinking-token-count-2026-05-13"`

  - `"server-side-fallback-2026-06-01"`

  - `"server-side-fallback-2026-07-01"`

  - `"fallback-credit-2026-06-01"`

  - `"fallback-credit-2026-07-01"`

  - `"agent-memory-2026-07-22"`

  - `"mid-conversation-tool-changes-2026-07-01"`

  - `"compact-2026-01-12"`

  - `"computer-use-2025-11-24"`

  - `"mcp-tunnels-2026-06-22"`

  - `"structured-outputs-2025-11-13"`

  - `"task-budgets-2026-03-13"`

  - `"thinking-display-updates-2026-08-18"`

  - `"mid-conversation-output-config-2026-07-01"`

  - `"thinking-binding-controls-2026-08-01"`

  - `"mid-conversation-system-clear-at-2026-08-21"`

  - `"compact-2026-09-04"`

  - `"inline-tools-2026-09-15"`

  - `"mcp-client-2026-09-15"`

  - `"ce-plugins-2026-09-01"`

  - `"spend-limit-reads-2026-09-26"`

  - `"telemetry-destinations-2026-08-11"`

  - `"webhooks-2026-10-07"`

  - `"admin-user-sign-out-2026-10-08"`

  - `"message-threads-2026-08-12"`

  - `"analytics-usage-cost-2026-08-24"`

  - `"experimental-claude-tag-2026-10-21"`

  - `"admin-ip-allowlist-2026-10-22"`

  - `"ce-claude-code-managed-settings-2026-10-06"`

  - `"ce-connectors-2026-09-16"`

  - `"ce-project-tags-2026-10-09"`

  - `"efs-2026-10-01"`

  - `"google-managed-data-controls-2026-09-01"`

  - `"mcp-client-2026-11-21"`

  - `"platform-efs-attestation-2026-11-05"`

  - `"resumption-2026-10-08"`

  - `"thinking-display-titles-2026-12-01"`

  - `"user-profiles-billing-2026-10-01"`

#### Body parameters

- `action: BetaClaudeTagBundleDomainAction`

  What happens to those requests.

  - `BetaClaudeTagBundleDomainAllow object`

    Let the requests through.

    - `type: "allow"`

  - `BetaClaudeTagBundleDomainBlock object`

    Refuse the requests.

    - `type: "block"`

- `match: BetaClaudeTagBundleDomainMatchParam`

  The requests to cover.

  - `hosts: array of string`

    The hosts. An entry is a hostname, or `*.` followed by a domain. `*.example.com` does not cover `example.com` itself. To allow every host, send `["*"]`. You cannot use `*` in a block or with other hosts.

  - `methods: optional array of BetaClaudeTagBundleDomainMethod or null`

    The HTTP methods. Null covers every method, including `POST` and `DELETE`. Defaults to `GET`, `HEAD`, and `OPTIONS` for an allow and to every method for a block.

    - `"GET"`

    - `"HEAD"`

    - `"POST"`

    - `"PUT"`

    - `"PATCH"`

    - `"DELETE"`

    - `"OPTIONS"`

  - `path_patterns: optional array of string or null`

    RE2 regular expressions for the paths. A pattern can match anywhere in the path. Null, the default, covers every path.

  - `ports: optional array of number or null`

    The port numbers. Defaults to `[443]` for an allow, and to null, which covers every port, for a block. It cannot be null for an allow.

#### Returns

- `BetaClaudeTagBundleDomain object`

  A network rule of a Bundle. It allows or blocks requests in the sessions that can use the Bundle.

  - `type: "bundle_domain"`

  - `id: string`

    The Bundle Domain's identifier. Starts with `apr_`.

  - `action: BetaClaudeTagBundleDomainAction`

    What happens to those requests.

    - `BetaClaudeTagBundleDomainAllow object`

      Let the requests through.

      - `type: "allow"`

    - `BetaClaudeTagBundleDomainBlock object`

      Refuse the requests.

      - `type: "block"`

  - `bundle_id: string`

    The Bundle's identifier. Starts with `capp_`.

  - `created_at: string`

    Time the Bundle Domain was created.

    format: date-time

  - `match: BetaClaudeTagBundleDomainMatch`

    The requests it covers.

    - `condition: string or null`

      A CEL expression that the requests also fit. Null when there is none. This API cannot set it.

    - `hosts: array of string`

      The hosts. An entry is a hostname, or `*.` followed by a domain, which covers the hosts under that domain and not the domain itself. `["*"]` covers every host. Never empty.

    - `methods: array of BetaClaudeTagBundleDomainMethod or null`

      The HTTP methods. Null for every method.

      - `"GET"`

      - `"HEAD"`

      - `"POST"`

      - `"PUT"`

      - `"PATCH"`

      - `"DELETE"`

      - `"OPTIONS"`

    - `path_patterns: array of string or null`

      RE2 regular expressions for the paths. Null for every path.

    - `ports: array of number or null`

      The ports. Null for every port.

  - `read_only: boolean`

    True when this API cannot update or delete the Bundle Domain.

  - `updated_at: string`

    Time of the last change to the Bundle Domain.

    format: date-time

#### Errors

Any method can also return the general [HTTP errors](https://platform.claude.com/docs/en/api/errors?sdk=http).

Each code below is the value of `error.details.error_code` in the response body.

- `bundle_attachment_not_supported` (HTTP status 400)

  The Bundle has an attachment this API does not support editing, so the Bundle can be changed only in claude.ai.

- `bundle_on_call` (HTTP status 400)

  This Bundle is managed in claude.ai and can't be changed through the API.

- `cmek_not_ruled_out` (HTTP status 400)

  The request is not supported for an organization that may use customer-managed encryption keys.

- `cmek_operation_unsupported` (HTTP status 400)

  The request is not supported for an organization that uses customer-managed encryption keys.

- `credential_host_restricted` (HTTP status 400)

  The organization has a network rule that blocks requests to a host in the request or requires approval for them.

- `domain_limit_exceeded` (HTTP status 400)

  The Bundle holds as many Bundle Domains as it can. Only a create returns this.

- `api_key_scope_missing` (HTTP status 403)

  The API key lacks the scope the request needs: `read:claude_tag` for a read, `write:claude_tag` for a change.

- `claude_tag_writes_not_enabled` (HTTP status 403)

  Changes through the Claude Tag API are not enabled for the organization.

- `compliance_configuration_restricted` (HTTP status 403)

  The organization's compliance configuration does not let Claude Tag store anything new.

- `organization_level_scoped_api_key_required` (HTTP status 403)

  The credential is not a scoped API key that is bound at the organization level.

- `remote_sessions_not_enabled` (HTTP status 403)

  Remote sessions are not enabled for the organization.

- `domain_already_exists` (HTTP status 409)

  Another Bundle Domain of the Bundle has the same `match` and `action`.

#### Example

```bash
curl https://api.anthropic.com/v1/organizations/claude_tag/bundles/$BUNDLE_ID/domains \
    -H 'Content-Type: application/json' \
    -H 'anthropic-version: 2026-10-21' \
    -H 'anthropic-beta: experimental-claude-tag-2026-10-21' \
    -H "Authorization: Bearer $ANTHROPIC_API_KEY" \
    -d '{
          "action": {
            "type": "allow"
          },
          "match": {
            "hosts": [
              "example.com"
            ]
          }
        }'
```

##### Response (200)

```json
{
  "id": "apr_01SvpyRQK3nN6eH9uhRA7n1q",
  "action": {
    "type": "allow"
  },
  "bundle_id": "capp_011CZkZjLP1cWxj5EtMmdgbq",
  "created_at": "2026-12-01T17:00:00Z",
  "match": {
    "condition": null,
    "hosts": [
      "example.com"
    ],
    "methods": [
      "GET",
      "HEAD",
      "OPTIONS"
    ],
    "path_patterns": [
      "^/docs(/|$)"
    ],
    "ports": [
      443
    ]
  },
  "read_only": false,
  "type": "bundle_domain",
  "updated_at": "2026-12-01T17:00:00Z"
}
```

### Get Bundle Domain

**GET** `/v1/organizations/claude_tag/bundles/{bundle_id}/domains/{domain_id}`

Get one Bundle Domain.

#### Path parameters

- `bundle_id: string`

  The Bundle's identifier, starting with `capp_`.

- `domain_id: string`

  The Bundle Domain's identifier, starting with `apr_`.

#### Headers

- `"anthropic-version": optional string`

  The version of the Claude API you want to use.

  Read more about versioning and our version history [here](https://platform.claude.com/docs/en/api/versioning?sdk=http).

- `"anthropic-beta": optional array of AnthropicBeta`

  This endpoint is in beta: requests must send `experimental-claude-tag-2026-10-21` in this header.

  - `string`

  - `"computer-use-2024-10-22"`

  - `"computer-use-2025-01-24"`

  - `"output-128k-2025-02-19"`

  - `"mcp-client-2025-04-04"`

  - `"mcp-client-2025-11-20"`

  - `"dev-full-thinking-2025-05-14"`

  - `"interleaved-thinking-2025-05-14"`

  - `"code-execution-2025-05-22"`

  - `"context-1m-2025-08-07"`

  - `"context-management-2025-06-27"`

  - `"model-context-window-exceeded-2025-08-26"`

  - `"fast-mode-2026-02-01"`

  - `"output-300k-2026-03-24"`

  - `"user-profiles-2026-03-24"`

  - `"user-profiles-2026-08-18"`

  - `"user-profiles-2026-09-04"`

  - `"advisor-tool-2026-03-01"`

  - `"managed-agents-2026-04-01"`

  - `"dreaming-2026-04-21"`

  - `"thinking-token-count-2026-05-13"`

  - `"server-side-fallback-2026-06-01"`

  - `"server-side-fallback-2026-07-01"`

  - `"fallback-credit-2026-06-01"`

  - `"fallback-credit-2026-07-01"`

  - `"agent-memory-2026-07-22"`

  - `"mid-conversation-tool-changes-2026-07-01"`

  - `"compact-2026-01-12"`

  - `"computer-use-2025-11-24"`

  - `"mcp-tunnels-2026-06-22"`

  - `"structured-outputs-2025-11-13"`

  - `"task-budgets-2026-03-13"`

  - `"thinking-display-updates-2026-08-18"`

  - `"mid-conversation-output-config-2026-07-01"`

  - `"thinking-binding-controls-2026-08-01"`

  - `"mid-conversation-system-clear-at-2026-08-21"`

  - `"compact-2026-09-04"`

  - `"inline-tools-2026-09-15"`

  - `"mcp-client-2026-09-15"`

  - `"ce-plugins-2026-09-01"`

  - `"spend-limit-reads-2026-09-26"`

  - `"telemetry-destinations-2026-08-11"`

  - `"webhooks-2026-10-07"`

  - `"admin-user-sign-out-2026-10-08"`

  - `"message-threads-2026-08-12"`

  - `"analytics-usage-cost-2026-08-24"`

  - `"experimental-claude-tag-2026-10-21"`

  - `"admin-ip-allowlist-2026-10-22"`

  - `"ce-claude-code-managed-settings-2026-10-06"`

  - `"ce-connectors-2026-09-16"`

  - `"ce-project-tags-2026-10-09"`

  - `"efs-2026-10-01"`

  - `"google-managed-data-controls-2026-09-01"`

  - `"mcp-client-2026-11-21"`

  - `"platform-efs-attestation-2026-11-05"`

  - `"resumption-2026-10-08"`

  - `"thinking-display-titles-2026-12-01"`

  - `"user-profiles-billing-2026-10-01"`

#### Returns

- `BetaClaudeTagBundleDomain object`

  A network rule of a Bundle. It allows or blocks requests in the sessions that can use the Bundle.

  - `type: "bundle_domain"`

  - `id: string`

    The Bundle Domain's identifier. Starts with `apr_`.

  - `action: BetaClaudeTagBundleDomainAction`

    What happens to those requests.

    - `BetaClaudeTagBundleDomainAllow object`

      Let the requests through.

      - `type: "allow"`

    - `BetaClaudeTagBundleDomainBlock object`

      Refuse the requests.

      - `type: "block"`

  - `bundle_id: string`

    The Bundle's identifier. Starts with `capp_`.

  - `created_at: string`

    Time the Bundle Domain was created.

    format: date-time

  - `match: BetaClaudeTagBundleDomainMatch`

    The requests it covers.

    - `condition: string or null`

      A CEL expression that the requests also fit. Null when there is none. This API cannot set it.

    - `hosts: array of string`

      The hosts. An entry is a hostname, or `*.` followed by a domain, which covers the hosts under that domain and not the domain itself. `["*"]` covers every host. Never empty.

    - `methods: array of BetaClaudeTagBundleDomainMethod or null`

      The HTTP methods. Null for every method.

      - `"GET"`

      - `"HEAD"`

      - `"POST"`

      - `"PUT"`

      - `"PATCH"`

      - `"DELETE"`

      - `"OPTIONS"`

    - `path_patterns: array of string or null`

      RE2 regular expressions for the paths. Null for every path.

    - `ports: array of number or null`

      The ports. Null for every port.

  - `read_only: boolean`

    True when this API cannot update or delete the Bundle Domain.

  - `updated_at: string`

    Time of the last change to the Bundle Domain.

    format: date-time

#### Errors

Any method can also return the general [HTTP errors](https://platform.claude.com/docs/en/api/errors?sdk=http).

Each code below is the value of `error.details.error_code` in the response body.

- `api_key_scope_missing` (HTTP status 403)

  The API key lacks the scope the request needs: `read:claude_tag` for a read, `write:claude_tag` for a change.

- `claude_tag_writes_not_enabled` (HTTP status 403)

  Changes through the Claude Tag API are not enabled for the organization.

- `compliance_configuration_restricted` (HTTP status 403)

  The organization's compliance configuration does not let Claude Tag store anything new.

- `organization_level_scoped_api_key_required` (HTTP status 403)

  The credential is not a scoped API key that is bound at the organization level.

#### Example

```bash
curl https://api.anthropic.com/v1/organizations/claude_tag/bundles/$BUNDLE_ID/domains/$DOMAIN_ID \
    -H 'anthropic-version: 2026-10-21' \
    -H 'anthropic-beta: experimental-claude-tag-2026-10-21' \
    -H "Authorization: Bearer $ANTHROPIC_API_KEY"
```

##### Response (200)

```json
{
  "id": "apr_01SvpyRQK3nN6eH9uhRA7n1q",
  "action": {
    "type": "allow"
  },
  "bundle_id": "capp_011CZkZjLP1cWxj5EtMmdgbq",
  "created_at": "2026-12-01T17:00:00Z",
  "match": {
    "condition": null,
    "hosts": [
      "example.com"
    ],
    "methods": [
      "GET",
      "HEAD",
      "OPTIONS"
    ],
    "path_patterns": [
      "^/docs(/|$)"
    ],
    "ports": [
      443
    ]
  },
  "read_only": false,
  "type": "bundle_domain",
  "updated_at": "2026-12-01T17:00:00Z"
}
```

### Update Bundle Domain

**POST** `/v1/organizations/claude_tag/bundles/{bundle_id}/domains/{domain_id}`

Change a Bundle Domain. It keeps its identifier. A field left out is unchanged, also inside `match`. A change of `action` must also send `ports`, `methods`, and `path_patterns`.

#### Path parameters

- `bundle_id: string`

  The Bundle's identifier, starting with `capp_`.

- `domain_id: string`

  The Bundle Domain's identifier, starting with `apr_`.

#### Headers

- `"anthropic-version": optional string`

  The version of the Claude API you want to use.

  Read more about versioning and our version history [here](https://platform.claude.com/docs/en/api/versioning?sdk=http).

- `"anthropic-beta": optional array of AnthropicBeta`

  This endpoint is in beta: requests must send `experimental-claude-tag-2026-10-21` in this header.

  - `string`

  - `"computer-use-2024-10-22"`

  - `"computer-use-2025-01-24"`

  - `"output-128k-2025-02-19"`

  - `"mcp-client-2025-04-04"`

  - `"mcp-client-2025-11-20"`

  - `"dev-full-thinking-2025-05-14"`

  - `"interleaved-thinking-2025-05-14"`

  - `"code-execution-2025-05-22"`

  - `"context-1m-2025-08-07"`

  - `"context-management-2025-06-27"`

  - `"model-context-window-exceeded-2025-08-26"`

  - `"fast-mode-2026-02-01"`

  - `"output-300k-2026-03-24"`

  - `"user-profiles-2026-03-24"`

  - `"user-profiles-2026-08-18"`

  - `"user-profiles-2026-09-04"`

  - `"advisor-tool-2026-03-01"`

  - `"managed-agents-2026-04-01"`

  - `"dreaming-2026-04-21"`

  - `"thinking-token-count-2026-05-13"`

  - `"server-side-fallback-2026-06-01"`

  - `"server-side-fallback-2026-07-01"`

  - `"fallback-credit-2026-06-01"`

  - `"fallback-credit-2026-07-01"`

  - `"agent-memory-2026-07-22"`

  - `"mid-conversation-tool-changes-2026-07-01"`

  - `"compact-2026-01-12"`

  - `"computer-use-2025-11-24"`

  - `"mcp-tunnels-2026-06-22"`

  - `"structured-outputs-2025-11-13"`

  - `"task-budgets-2026-03-13"`

  - `"thinking-display-updates-2026-08-18"`

  - `"mid-conversation-output-config-2026-07-01"`

  - `"thinking-binding-controls-2026-08-01"`

  - `"mid-conversation-system-clear-at-2026-08-21"`

  - `"compact-2026-09-04"`

  - `"inline-tools-2026-09-15"`

  - `"mcp-client-2026-09-15"`

  - `"ce-plugins-2026-09-01"`

  - `"spend-limit-reads-2026-09-26"`

  - `"telemetry-destinations-2026-08-11"`

  - `"webhooks-2026-10-07"`

  - `"admin-user-sign-out-2026-10-08"`

  - `"message-threads-2026-08-12"`

  - `"analytics-usage-cost-2026-08-24"`

  - `"experimental-claude-tag-2026-10-21"`

  - `"admin-ip-allowlist-2026-10-22"`

  - `"ce-claude-code-managed-settings-2026-10-06"`

  - `"ce-connectors-2026-09-16"`

  - `"ce-project-tags-2026-10-09"`

  - `"efs-2026-10-01"`

  - `"google-managed-data-controls-2026-09-01"`

  - `"mcp-client-2026-11-21"`

  - `"platform-efs-attestation-2026-11-05"`

  - `"resumption-2026-10-08"`

  - `"thinking-display-titles-2026-12-01"`

  - `"user-profiles-billing-2026-10-01"`

#### Body parameters

- `action: optional BetaClaudeTagBundleDomainAction`

  What happens to those requests.

  - `BetaClaudeTagBundleDomainAllow object`

    Let the requests through.

    - `type: "allow"`

  - `BetaClaudeTagBundleDomainBlock object`

    Refuse the requests.

    - `type: "block"`

- `match: optional BetaClaudeTagBundleDomainMatchUpdate`

  The requests to cover.

  - `hosts: optional array of string`

    The hosts, as the whole list. An entry is a hostname, or `*.` followed by a domain. `*.example.com` does not cover `example.com` itself. To allow every host, send `["*"]`. You cannot use `*` in a block or with other hosts.

  - `methods: optional array of BetaClaudeTagBundleDomainMethod or null`

    The HTTP methods, as the whole list. Null covers every method, including `POST` and `DELETE`.

    - `"GET"`

    - `"HEAD"`

    - `"POST"`

    - `"PUT"`

    - `"PATCH"`

    - `"DELETE"`

    - `"OPTIONS"`

  - `path_patterns: optional array of string or null`

    RE2 regular expressions for the paths, as the whole list. A pattern can match anywhere in the path. Null covers every path.

  - `ports: optional array of number or null`

    The port numbers, as the whole list. Null covers every port. It cannot be null for an allow.

#### Returns

- `BetaClaudeTagBundleDomain object`

  A network rule of a Bundle. It allows or blocks requests in the sessions that can use the Bundle.

  - `type: "bundle_domain"`

  - `id: string`

    The Bundle Domain's identifier. Starts with `apr_`.

  - `action: BetaClaudeTagBundleDomainAction`

    What happens to those requests.

    - `BetaClaudeTagBundleDomainAllow object`

      Let the requests through.

      - `type: "allow"`

    - `BetaClaudeTagBundleDomainBlock object`

      Refuse the requests.

      - `type: "block"`

  - `bundle_id: string`

    The Bundle's identifier. Starts with `capp_`.

  - `created_at: string`

    Time the Bundle Domain was created.

    format: date-time

  - `match: BetaClaudeTagBundleDomainMatch`

    The requests it covers.

    - `condition: string or null`

      A CEL expression that the requests also fit. Null when there is none. This API cannot set it.

    - `hosts: array of string`

      The hosts. An entry is a hostname, or `*.` followed by a domain, which covers the hosts under that domain and not the domain itself. `["*"]` covers every host. Never empty.

    - `methods: array of BetaClaudeTagBundleDomainMethod or null`

      The HTTP methods. Null for every method.

      - `"GET"`

      - `"HEAD"`

      - `"POST"`

      - `"PUT"`

      - `"PATCH"`

      - `"DELETE"`

      - `"OPTIONS"`

    - `path_patterns: array of string or null`

      RE2 regular expressions for the paths. Null for every path.

    - `ports: array of number or null`

      The ports. Null for every port.

  - `read_only: boolean`

    True when this API cannot update or delete the Bundle Domain.

  - `updated_at: string`

    Time of the last change to the Bundle Domain.

    format: date-time

#### Errors

Any method can also return the general [HTTP errors](https://platform.claude.com/docs/en/api/errors?sdk=http).

Each code below is the value of `error.details.error_code` in the response body.

- `bundle_attachment_not_supported` (HTTP status 400)

  The Bundle has an attachment this API does not support editing, so the Bundle can be changed only in claude.ai.

- `bundle_on_call` (HTTP status 400)

  This Bundle is managed in claude.ai and can't be changed through the API.

- `cmek_not_ruled_out` (HTTP status 400)

  The request is not supported for an organization that may use customer-managed encryption keys.

- `cmek_operation_unsupported` (HTTP status 400)

  The request is not supported for an organization that uses customer-managed encryption keys.

- `credential_host_restricted` (HTTP status 400)

  The organization has a network rule that blocks requests to a host in the request or requires approval for them.

- `domain_limit_exceeded` (HTTP status 400)

  The Bundle holds as many Bundle Domains as it can. Only a create returns this.

- `domain_read_only` (HTTP status 400)

  The Bundle Domain is read-only.

- `api_key_scope_missing` (HTTP status 403)

  The API key lacks the scope the request needs: `read:claude_tag` for a read, `write:claude_tag` for a change.

- `claude_tag_writes_not_enabled` (HTTP status 403)

  Changes through the Claude Tag API are not enabled for the organization.

- `compliance_configuration_restricted` (HTTP status 403)

  The organization's compliance configuration does not let Claude Tag store anything new.

- `organization_level_scoped_api_key_required` (HTTP status 403)

  The credential is not a scoped API key that is bound at the organization level.

- `remote_sessions_not_enabled` (HTTP status 403)

  Remote sessions are not enabled for the organization.

- `domain_already_exists` (HTTP status 409)

  Another Bundle Domain of the Bundle has the same `match` and `action`.

- `slack_channel_set_up_settings_conflict` (HTTP status 409)

  The request set the channel up, and something else then changed the channel or removed it. Nothing of `settings` was stored.

#### Example

```bash
curl https://api.anthropic.com/v1/organizations/claude_tag/bundles/$BUNDLE_ID/domains/$DOMAIN_ID \
    -H 'Content-Type: application/json' \
    -H 'anthropic-version: 2026-10-21' \
    -H 'anthropic-beta: experimental-claude-tag-2026-10-21' \
    -H "Authorization: Bearer $ANTHROPIC_API_KEY" \
    -d '{
          "match": {
            "hosts": [
              "example.com",
              "*.example.com"
            ]
          }
        }'
```

##### Response (200)

```json
{
  "id": "apr_01SvpyRQK3nN6eH9uhRA7n1q",
  "action": {
    "type": "allow"
  },
  "bundle_id": "capp_011CZkZjLP1cWxj5EtMmdgbq",
  "created_at": "2026-12-01T17:00:00Z",
  "match": {
    "condition": null,
    "hosts": [
      "example.com"
    ],
    "methods": [
      "GET",
      "HEAD",
      "OPTIONS"
    ],
    "path_patterns": [
      "^/docs(/|$)"
    ],
    "ports": [
      443
    ]
  },
  "read_only": false,
  "type": "bundle_domain",
  "updated_at": "2026-12-01T17:00:00Z"
}
```

### Delete Bundle Domain

**DELETE** `/v1/organizations/claude_tag/bundles/{bundle_id}/domains/{domain_id}`

Delete a Bundle Domain. Requests that it allowed or blocked are then decided by what else covers them.

#### Path parameters

- `bundle_id: string`

  The Bundle's identifier, starting with `capp_`.

- `domain_id: string`

  The Bundle Domain's identifier, starting with `apr_`.

#### Headers

- `"anthropic-version": optional string`

  The version of the Claude API you want to use.

  Read more about versioning and our version history [here](https://platform.claude.com/docs/en/api/versioning?sdk=http).

- `"anthropic-beta": optional array of AnthropicBeta`

  This endpoint is in beta: requests must send `experimental-claude-tag-2026-10-21` in this header.

  - `string`

  - `"computer-use-2024-10-22"`

  - `"computer-use-2025-01-24"`

  - `"output-128k-2025-02-19"`

  - `"mcp-client-2025-04-04"`

  - `"mcp-client-2025-11-20"`

  - `"dev-full-thinking-2025-05-14"`

  - `"interleaved-thinking-2025-05-14"`

  - `"code-execution-2025-05-22"`

  - `"context-1m-2025-08-07"`

  - `"context-management-2025-06-27"`

  - `"model-context-window-exceeded-2025-08-26"`

  - `"fast-mode-2026-02-01"`

  - `"output-300k-2026-03-24"`

  - `"user-profiles-2026-03-24"`

  - `"user-profiles-2026-08-18"`

  - `"user-profiles-2026-09-04"`

  - `"advisor-tool-2026-03-01"`

  - `"managed-agents-2026-04-01"`

  - `"dreaming-2026-04-21"`

  - `"thinking-token-count-2026-05-13"`

  - `"server-side-fallback-2026-06-01"`

  - `"server-side-fallback-2026-07-01"`

  - `"fallback-credit-2026-06-01"`

  - `"fallback-credit-2026-07-01"`

  - `"agent-memory-2026-07-22"`

  - `"mid-conversation-tool-changes-2026-07-01"`

  - `"compact-2026-01-12"`

  - `"computer-use-2025-11-24"`

  - `"mcp-tunnels-2026-06-22"`

  - `"structured-outputs-2025-11-13"`

  - `"task-budgets-2026-03-13"`

  - `"thinking-display-updates-2026-08-18"`

  - `"mid-conversation-output-config-2026-07-01"`

  - `"thinking-binding-controls-2026-08-01"`

  - `"mid-conversation-system-clear-at-2026-08-21"`

  - `"compact-2026-09-04"`

  - `"inline-tools-2026-09-15"`

  - `"mcp-client-2026-09-15"`

  - `"ce-plugins-2026-09-01"`

  - `"spend-limit-reads-2026-09-26"`

  - `"telemetry-destinations-2026-08-11"`

  - `"webhooks-2026-10-07"`

  - `"admin-user-sign-out-2026-10-08"`

  - `"message-threads-2026-08-12"`

  - `"analytics-usage-cost-2026-08-24"`

  - `"experimental-claude-tag-2026-10-21"`

  - `"admin-ip-allowlist-2026-10-22"`

  - `"ce-claude-code-managed-settings-2026-10-06"`

  - `"ce-connectors-2026-09-16"`

  - `"ce-project-tags-2026-10-09"`

  - `"efs-2026-10-01"`

  - `"google-managed-data-controls-2026-09-01"`

  - `"mcp-client-2026-11-21"`

  - `"platform-efs-attestation-2026-11-05"`

  - `"resumption-2026-10-08"`

  - `"thinking-display-titles-2026-12-01"`

  - `"user-profiles-billing-2026-10-01"`

#### Returns

- `BetaClaudeTagDeletedBundleDomain object`

  Confirms that a Bundle Domain was deleted.

  - `type: "bundle_domain_deleted"`

  - `bundle_domain_id: string`

    The identifier the Bundle Domain had.

#### Errors

Any method can also return the general [HTTP errors](https://platform.claude.com/docs/en/api/errors?sdk=http).

Each code below is the value of `error.details.error_code` in the response body.

- `bundle_attachment_not_supported` (HTTP status 400)

  The Bundle has an attachment this API does not support editing, so the Bundle can be changed only in claude.ai.

- `bundle_on_call` (HTTP status 400)

  This Bundle is managed in claude.ai and can't be changed through the API.

- `domain_read_only` (HTTP status 400)

  The Bundle Domain is read-only.

- `api_key_scope_missing` (HTTP status 403)

  The API key lacks the scope the request needs: `read:claude_tag` for a read, `write:claude_tag` for a change.

- `claude_tag_writes_not_enabled` (HTTP status 403)

  Changes through the Claude Tag API are not enabled for the organization.

- `compliance_configuration_restricted` (HTTP status 403)

  The organization's compliance configuration does not let Claude Tag store anything new.

- `organization_level_scoped_api_key_required` (HTTP status 403)

  The credential is not a scoped API key that is bound at the organization level.

- `slack_channel_set_up_settings_conflict` (HTTP status 409)

  The request set the channel up, and something else then changed the channel or removed it. Nothing of `settings` was stored.

#### Example

```bash
curl https://api.anthropic.com/v1/organizations/claude_tag/bundles/$BUNDLE_ID/domains/$DOMAIN_ID \
    -X DELETE \
    -H 'anthropic-version: 2026-10-21' \
    -H 'anthropic-beta: experimental-claude-tag-2026-10-21' \
    -H "Authorization: Bearer $ANTHROPIC_API_KEY"
```

##### Response (200)

```json
{
  "bundle_domain_id": "bundle_domain_id",
  "type": "bundle_domain_deleted"
}
```

## Organization › Claude Tag › Bundles › Targets

### List Bundle Targets

**GET** `/v1/organizations/claude_tag/bundles/{bundle_id}/targets`

List the Slack channels and Slack workspaces a Bundle is attached to, newest first by `created_at`. Only channels and workspaces the organization owns are listed; a Bundle that is attached to anything else has no Bundle Target for it.

#### Path parameters

- `bundle_id: string`

  The Bundle's identifier, starting with `capp_`.

#### Query parameters

- `limit: optional number`

  Number of items to return per page, between 1 and 100. Defaults to 20.

  format: int32, maximum: 100

- `page: optional string`

  Opaque cursor from a previous response's `next_page`.

#### Headers

- `"anthropic-version": optional string`

  The version of the Claude API you want to use.

  Read more about versioning and our version history [here](https://platform.claude.com/docs/en/api/versioning?sdk=http).

- `"anthropic-beta": optional array of AnthropicBeta`

  This endpoint is in beta: requests must send `experimental-claude-tag-2026-10-21` in this header.

  - `string`

  - `"computer-use-2024-10-22"`

  - `"computer-use-2025-01-24"`

  - `"output-128k-2025-02-19"`

  - `"mcp-client-2025-04-04"`

  - `"mcp-client-2025-11-20"`

  - `"dev-full-thinking-2025-05-14"`

  - `"interleaved-thinking-2025-05-14"`

  - `"code-execution-2025-05-22"`

  - `"context-1m-2025-08-07"`

  - `"context-management-2025-06-27"`

  - `"model-context-window-exceeded-2025-08-26"`

  - `"fast-mode-2026-02-01"`

  - `"output-300k-2026-03-24"`

  - `"user-profiles-2026-03-24"`

  - `"user-profiles-2026-08-18"`

  - `"user-profiles-2026-09-04"`

  - `"advisor-tool-2026-03-01"`

  - `"managed-agents-2026-04-01"`

  - `"dreaming-2026-04-21"`

  - `"thinking-token-count-2026-05-13"`

  - `"server-side-fallback-2026-06-01"`

  - `"server-side-fallback-2026-07-01"`

  - `"fallback-credit-2026-06-01"`

  - `"fallback-credit-2026-07-01"`

  - `"agent-memory-2026-07-22"`

  - `"mid-conversation-tool-changes-2026-07-01"`

  - `"compact-2026-01-12"`

  - `"computer-use-2025-11-24"`

  - `"mcp-tunnels-2026-06-22"`

  - `"structured-outputs-2025-11-13"`

  - `"task-budgets-2026-03-13"`

  - `"thinking-display-updates-2026-08-18"`

  - `"mid-conversation-output-config-2026-07-01"`

  - `"thinking-binding-controls-2026-08-01"`

  - `"mid-conversation-system-clear-at-2026-08-21"`

  - `"compact-2026-09-04"`

  - `"inline-tools-2026-09-15"`

  - `"mcp-client-2026-09-15"`

  - `"ce-plugins-2026-09-01"`

  - `"spend-limit-reads-2026-09-26"`

  - `"telemetry-destinations-2026-08-11"`

  - `"webhooks-2026-10-07"`

  - `"admin-user-sign-out-2026-10-08"`

  - `"message-threads-2026-08-12"`

  - `"analytics-usage-cost-2026-08-24"`

  - `"experimental-claude-tag-2026-10-21"`

  - `"admin-ip-allowlist-2026-10-22"`

  - `"ce-claude-code-managed-settings-2026-10-06"`

  - `"ce-connectors-2026-09-16"`

  - `"ce-project-tags-2026-10-09"`

  - `"efs-2026-10-01"`

  - `"google-managed-data-controls-2026-09-01"`

  - `"mcp-client-2026-11-21"`

  - `"platform-efs-attestation-2026-11-05"`

  - `"resumption-2026-10-08"`

  - `"thinking-display-titles-2026-12-01"`

  - `"user-profiles-billing-2026-10-01"`

#### Returns

- `data: array of BetaClaudeTagBundleTarget`

  Bundle Targets on this page, newest first.

  - `BetaClaudeTagSlackChannelBundleTarget object`

    One Bundle attached to one Slack channel. The Bundle can be used in that channel only.

    - `type: "slack_channel"`

    - `id: string`

      The Bundle Target's identifier. Starts with `btgt_`. No two Bundle Targets have the same one, and the same Bundle and target always give the same one, also after a detach and a new attach. It is opaque.

    - `created_at: string`

      Time the Bundle was attached.

      format: date-time

    - `slack_channel_id: string`

      The identifier of the Slack channel the Bundle is attached to, starting with `slch_`. It is the channel object's `id`, not Slack's `channel_id`.

  - `BetaClaudeTagSlackWorkspaceBundleTarget object`

    One Bundle attached to one Slack workspace. The Bundle can be used in the workspace and in every channel in it.

    - `type: "slack_workspace"`

    - `id: string`

      The Bundle Target's identifier. Starts with `btgt_`. No two Bundle Targets have the same one, and the same Bundle and target always give the same one, also after a detach and a new attach. It is opaque.

    - `created_at: string`

      Time the Bundle was attached.

      format: date-time

    - `slack_workspace_id: string`

      The identifier of the Slack workspace the Bundle is attached to, starting with `slws_`.

- `next_page: string or null`

  Cursor for the next page. Null on the last page.

#### Errors

Any method can also return the general [HTTP errors](https://platform.claude.com/docs/en/api/errors?sdk=http).

Each code below is the value of `error.details.error_code` in the response body.

- `api_key_scope_missing` (HTTP status 403)

  The API key lacks the scope the request needs: `read:claude_tag` for a read, `write:claude_tag` for a change.

- `claude_tag_writes_not_enabled` (HTTP status 403)

  Changes through the Claude Tag API are not enabled for the organization.

- `compliance_configuration_restricted` (HTTP status 403)

  The organization's compliance configuration does not let Claude Tag store anything new.

- `organization_level_scoped_api_key_required` (HTTP status 403)

  The credential is not a scoped API key that is bound at the organization level.

#### Example

```bash
curl https://api.anthropic.com/v1/organizations/claude_tag/bundles/$BUNDLE_ID/targets \
    -H 'anthropic-version: 2026-10-21' \
    -H 'anthropic-beta: experimental-claude-tag-2026-10-21' \
    -H "Authorization: Bearer $ANTHROPIC_API_KEY"
```

##### Response (200)

```json
{
  "data": [
    {
      "id": "id",
      "created_at": "2019-12-27T18:11:19.117Z",
      "slack_channel_id": "slack_channel_id",
      "type": "slack_channel"
    }
  ],
  "next_page": "next_page"
}
```

### Attach Bundle

**POST** `/v1/organizations/claude_tag/bundles/{bundle_id}/targets`

Attach a Bundle to a Slack channel or a Slack workspace. A Bundle attached to a workspace can be used in the workspace and in every channel in it. Attaching a Bundle to a channel or workspace it is already attached to returns the existing Bundle Target. The channel or workspace must be set up: attaching never sets a channel up. A group direct message takes no Bundle and returns 400.

#### Path parameters

- `bundle_id: string`

  The Bundle's identifier, starting with `capp_`.

#### Headers

- `"anthropic-version": optional string`

  The version of the Claude API you want to use.

  Read more about versioning and our version history [here](https://platform.claude.com/docs/en/api/versioning?sdk=http).

- `"anthropic-beta": optional array of AnthropicBeta`

  This endpoint is in beta: requests must send `experimental-claude-tag-2026-10-21` in this header.

  - `string`

  - `"computer-use-2024-10-22"`

  - `"computer-use-2025-01-24"`

  - `"output-128k-2025-02-19"`

  - `"mcp-client-2025-04-04"`

  - `"mcp-client-2025-11-20"`

  - `"dev-full-thinking-2025-05-14"`

  - `"interleaved-thinking-2025-05-14"`

  - `"code-execution-2025-05-22"`

  - `"context-1m-2025-08-07"`

  - `"context-management-2025-06-27"`

  - `"model-context-window-exceeded-2025-08-26"`

  - `"fast-mode-2026-02-01"`

  - `"output-300k-2026-03-24"`

  - `"user-profiles-2026-03-24"`

  - `"user-profiles-2026-08-18"`

  - `"user-profiles-2026-09-04"`

  - `"advisor-tool-2026-03-01"`

  - `"managed-agents-2026-04-01"`

  - `"dreaming-2026-04-21"`

  - `"thinking-token-count-2026-05-13"`

  - `"server-side-fallback-2026-06-01"`

  - `"server-side-fallback-2026-07-01"`

  - `"fallback-credit-2026-06-01"`

  - `"fallback-credit-2026-07-01"`

  - `"agent-memory-2026-07-22"`

  - `"mid-conversation-tool-changes-2026-07-01"`

  - `"compact-2026-01-12"`

  - `"computer-use-2025-11-24"`

  - `"mcp-tunnels-2026-06-22"`

  - `"structured-outputs-2025-11-13"`

  - `"task-budgets-2026-03-13"`

  - `"thinking-display-updates-2026-08-18"`

  - `"mid-conversation-output-config-2026-07-01"`

  - `"thinking-binding-controls-2026-08-01"`

  - `"mid-conversation-system-clear-at-2026-08-21"`

  - `"compact-2026-09-04"`

  - `"inline-tools-2026-09-15"`

  - `"mcp-client-2026-09-15"`

  - `"ce-plugins-2026-09-01"`

  - `"spend-limit-reads-2026-09-26"`

  - `"telemetry-destinations-2026-08-11"`

  - `"webhooks-2026-10-07"`

  - `"admin-user-sign-out-2026-10-08"`

  - `"message-threads-2026-08-12"`

  - `"analytics-usage-cost-2026-08-24"`

  - `"experimental-claude-tag-2026-10-21"`

  - `"admin-ip-allowlist-2026-10-22"`

  - `"ce-claude-code-managed-settings-2026-10-06"`

  - `"ce-connectors-2026-09-16"`

  - `"ce-project-tags-2026-10-09"`

  - `"efs-2026-10-01"`

  - `"google-managed-data-controls-2026-09-01"`

  - `"mcp-client-2026-11-21"`

  - `"platform-efs-attestation-2026-11-05"`

  - `"resumption-2026-10-08"`

  - `"thinking-display-titles-2026-12-01"`

  - `"user-profiles-billing-2026-10-01"`

#### Body parameters

- `target: BetaClaudeTagBundleTargetCreate`

  - `BetaClaudeTagSlackChannelBundleTargetCreate object`

    Attach the Bundle to a Slack channel.

    - `type: "slack_channel"`

    - `slack_channel_id: string`

      The identifier of the Slack channel to attach the Bundle to, starting with `slch_`. It is the channel object's `id`, not Slack's `channel_id`.

      minLength: 8, maxLength: 64

  - `BetaClaudeTagSlackWorkspaceBundleTargetCreate object`

    Attach the Bundle to a Slack workspace.

    - `type: "slack_workspace"`

    - `slack_workspace_id: string`

      The identifier of the Slack workspace to attach the Bundle to, starting with `slws_`.

      minLength: 8, maxLength: 64

#### Returns

- `BetaClaudeTagBundleTarget = BetaClaudeTagSlackChannelBundleTarget or BetaClaudeTagSlackWorkspaceBundleTarget`

  One Bundle attached to one Slack channel or one Slack workspace. More types of target can be added.

  - `BetaClaudeTagSlackChannelBundleTarget object`

    One Bundle attached to one Slack channel. The Bundle can be used in that channel only.

    - `type: "slack_channel"`

    - `id: string`

      The Bundle Target's identifier. Starts with `btgt_`. No two Bundle Targets have the same one, and the same Bundle and target always give the same one, also after a detach and a new attach. It is opaque.

    - `created_at: string`

      Time the Bundle was attached.

      format: date-time

    - `slack_channel_id: string`

      The identifier of the Slack channel the Bundle is attached to, starting with `slch_`. It is the channel object's `id`, not Slack's `channel_id`.

  - `BetaClaudeTagSlackWorkspaceBundleTarget object`

    One Bundle attached to one Slack workspace. The Bundle can be used in the workspace and in every channel in it.

    - `type: "slack_workspace"`

    - `id: string`

      The Bundle Target's identifier. Starts with `btgt_`. No two Bundle Targets have the same one, and the same Bundle and target always give the same one, also after a detach and a new attach. It is opaque.

    - `created_at: string`

      Time the Bundle was attached.

      format: date-time

    - `slack_workspace_id: string`

      The identifier of the Slack workspace the Bundle is attached to, starting with `slws_`.

#### Errors

Any method can also return the general [HTTP errors](https://platform.claude.com/docs/en/api/errors?sdk=http).

Each code below is the value of `error.details.error_code` in the response body.

- `api_key_scope_missing` (HTTP status 403)

  The API key lacks the scope the request needs: `read:claude_tag` for a read, `write:claude_tag` for a change.

- `claude_tag_writes_not_enabled` (HTTP status 403)

  Changes through the Claude Tag API are not enabled for the organization.

- `compliance_configuration_restricted` (HTTP status 403)

  The organization's compliance configuration does not let Claude Tag store anything new.

- `organization_level_scoped_api_key_required` (HTTP status 403)

  The credential is not a scoped API key that is bound at the organization level.

#### Example

```bash
curl https://api.anthropic.com/v1/organizations/claude_tag/bundles/$BUNDLE_ID/targets \
    -H 'Content-Type: application/json' \
    -H 'anthropic-version: 2026-10-21' \
    -H 'anthropic-beta: experimental-claude-tag-2026-10-21' \
    -H "Authorization: Bearer $ANTHROPIC_API_KEY" \
    -d '{
          "slack_channel_id": "slch_01SvpyRQK3nN6eH9uhRA7n1q",
          "type": "slack_channel"
        }'
```

##### Response (200)

```json
{
  "id": "id",
  "created_at": "2019-12-27T18:11:19.117Z",
  "slack_channel_id": "slack_channel_id",
  "type": "slack_channel"
}
```

### Get Bundle Target

**GET** `/v1/organizations/claude_tag/bundles/{bundle_id}/targets/{target_id}`

Get one Bundle Target. Returns 404 when `target_id` is the identifier of another Bundle's Bundle Target, or the Bundle Target was detached.

#### Path parameters

- `bundle_id: string`

  The Bundle's identifier, starting with `capp_`.

- `target_id: string`

  The Bundle Target's identifier, starting with `btgt_`. Attach Bundle and List Bundle Targets return it. It is never the identifier of the channel or workspace.

#### Headers

- `"anthropic-version": optional string`

  The version of the Claude API you want to use.

  Read more about versioning and our version history [here](https://platform.claude.com/docs/en/api/versioning?sdk=http).

- `"anthropic-beta": optional array of AnthropicBeta`

  This endpoint is in beta: requests must send `experimental-claude-tag-2026-10-21` in this header.

  - `string`

  - `"computer-use-2024-10-22"`

  - `"computer-use-2025-01-24"`

  - `"output-128k-2025-02-19"`

  - `"mcp-client-2025-04-04"`

  - `"mcp-client-2025-11-20"`

  - `"dev-full-thinking-2025-05-14"`

  - `"interleaved-thinking-2025-05-14"`

  - `"code-execution-2025-05-22"`

  - `"context-1m-2025-08-07"`

  - `"context-management-2025-06-27"`

  - `"model-context-window-exceeded-2025-08-26"`

  - `"fast-mode-2026-02-01"`

  - `"output-300k-2026-03-24"`

  - `"user-profiles-2026-03-24"`

  - `"user-profiles-2026-08-18"`

  - `"user-profiles-2026-09-04"`

  - `"advisor-tool-2026-03-01"`

  - `"managed-agents-2026-04-01"`

  - `"dreaming-2026-04-21"`

  - `"thinking-token-count-2026-05-13"`

  - `"server-side-fallback-2026-06-01"`

  - `"server-side-fallback-2026-07-01"`

  - `"fallback-credit-2026-06-01"`

  - `"fallback-credit-2026-07-01"`

  - `"agent-memory-2026-07-22"`

  - `"mid-conversation-tool-changes-2026-07-01"`

  - `"compact-2026-01-12"`

  - `"computer-use-2025-11-24"`

  - `"mcp-tunnels-2026-06-22"`

  - `"structured-outputs-2025-11-13"`

  - `"task-budgets-2026-03-13"`

  - `"thinking-display-updates-2026-08-18"`

  - `"mid-conversation-output-config-2026-07-01"`

  - `"thinking-binding-controls-2026-08-01"`

  - `"mid-conversation-system-clear-at-2026-08-21"`

  - `"compact-2026-09-04"`

  - `"inline-tools-2026-09-15"`

  - `"mcp-client-2026-09-15"`

  - `"ce-plugins-2026-09-01"`

  - `"spend-limit-reads-2026-09-26"`

  - `"telemetry-destinations-2026-08-11"`

  - `"webhooks-2026-10-07"`

  - `"admin-user-sign-out-2026-10-08"`

  - `"message-threads-2026-08-12"`

  - `"analytics-usage-cost-2026-08-24"`

  - `"experimental-claude-tag-2026-10-21"`

  - `"admin-ip-allowlist-2026-10-22"`

  - `"ce-claude-code-managed-settings-2026-10-06"`

  - `"ce-connectors-2026-09-16"`

  - `"ce-project-tags-2026-10-09"`

  - `"efs-2026-10-01"`

  - `"google-managed-data-controls-2026-09-01"`

  - `"mcp-client-2026-11-21"`

  - `"platform-efs-attestation-2026-11-05"`

  - `"resumption-2026-10-08"`

  - `"thinking-display-titles-2026-12-01"`

  - `"user-profiles-billing-2026-10-01"`

#### Returns

- `BetaClaudeTagBundleTarget = BetaClaudeTagSlackChannelBundleTarget or BetaClaudeTagSlackWorkspaceBundleTarget`

  One Bundle attached to one Slack channel or one Slack workspace. More types of target can be added.

  - `BetaClaudeTagSlackChannelBundleTarget object`

    One Bundle attached to one Slack channel. The Bundle can be used in that channel only.

    - `type: "slack_channel"`

    - `id: string`

      The Bundle Target's identifier. Starts with `btgt_`. No two Bundle Targets have the same one, and the same Bundle and target always give the same one, also after a detach and a new attach. It is opaque.

    - `created_at: string`

      Time the Bundle was attached.

      format: date-time

    - `slack_channel_id: string`

      The identifier of the Slack channel the Bundle is attached to, starting with `slch_`. It is the channel object's `id`, not Slack's `channel_id`.

  - `BetaClaudeTagSlackWorkspaceBundleTarget object`

    One Bundle attached to one Slack workspace. The Bundle can be used in the workspace and in every channel in it.

    - `type: "slack_workspace"`

    - `id: string`

      The Bundle Target's identifier. Starts with `btgt_`. No two Bundle Targets have the same one, and the same Bundle and target always give the same one, also after a detach and a new attach. It is opaque.

    - `created_at: string`

      Time the Bundle was attached.

      format: date-time

    - `slack_workspace_id: string`

      The identifier of the Slack workspace the Bundle is attached to, starting with `slws_`.

#### Errors

Any method can also return the general [HTTP errors](https://platform.claude.com/docs/en/api/errors?sdk=http).

Each code below is the value of `error.details.error_code` in the response body.

- `api_key_scope_missing` (HTTP status 403)

  The API key lacks the scope the request needs: `read:claude_tag` for a read, `write:claude_tag` for a change.

- `claude_tag_writes_not_enabled` (HTTP status 403)

  Changes through the Claude Tag API are not enabled for the organization.

- `compliance_configuration_restricted` (HTTP status 403)

  The organization's compliance configuration does not let Claude Tag store anything new.

- `organization_level_scoped_api_key_required` (HTTP status 403)

  The credential is not a scoped API key that is bound at the organization level.

#### Example

```bash
curl https://api.anthropic.com/v1/organizations/claude_tag/bundles/$BUNDLE_ID/targets/$TARGET_ID \
    -H 'anthropic-version: 2026-10-21' \
    -H 'anthropic-beta: experimental-claude-tag-2026-10-21' \
    -H "Authorization: Bearer $ANTHROPIC_API_KEY"
```

##### Response (200)

```json
{
  "id": "id",
  "created_at": "2019-12-27T18:11:19.117Z",
  "slack_channel_id": "slack_channel_id",
  "type": "slack_channel"
}
```

### Detach Bundle

**DELETE** `/v1/organizations/claude_tag/bundles/{bundle_id}/targets/{target_id}`

Detach a Bundle from a Slack channel or a Slack workspace. A repeated detach returns 404.

#### Path parameters

- `bundle_id: string`

  The Bundle's identifier, starting with `capp_`.

- `target_id: string`

  The Bundle Target's identifier, starting with `btgt_`. Attach Bundle and List Bundle Targets return it. It is never the identifier of the channel or workspace.

#### Headers

- `"anthropic-version": optional string`

  The version of the Claude API you want to use.

  Read more about versioning and our version history [here](https://platform.claude.com/docs/en/api/versioning?sdk=http).

- `"anthropic-beta": optional array of AnthropicBeta`

  This endpoint is in beta: requests must send `experimental-claude-tag-2026-10-21` in this header.

  - `string`

  - `"computer-use-2024-10-22"`

  - `"computer-use-2025-01-24"`

  - `"output-128k-2025-02-19"`

  - `"mcp-client-2025-04-04"`

  - `"mcp-client-2025-11-20"`

  - `"dev-full-thinking-2025-05-14"`

  - `"interleaved-thinking-2025-05-14"`

  - `"code-execution-2025-05-22"`

  - `"context-1m-2025-08-07"`

  - `"context-management-2025-06-27"`

  - `"model-context-window-exceeded-2025-08-26"`

  - `"fast-mode-2026-02-01"`

  - `"output-300k-2026-03-24"`

  - `"user-profiles-2026-03-24"`

  - `"user-profiles-2026-08-18"`

  - `"user-profiles-2026-09-04"`

  - `"advisor-tool-2026-03-01"`

  - `"managed-agents-2026-04-01"`

  - `"dreaming-2026-04-21"`

  - `"thinking-token-count-2026-05-13"`

  - `"server-side-fallback-2026-06-01"`

  - `"server-side-fallback-2026-07-01"`

  - `"fallback-credit-2026-06-01"`

  - `"fallback-credit-2026-07-01"`

  - `"agent-memory-2026-07-22"`

  - `"mid-conversation-tool-changes-2026-07-01"`

  - `"compact-2026-01-12"`

  - `"computer-use-2025-11-24"`

  - `"mcp-tunnels-2026-06-22"`

  - `"structured-outputs-2025-11-13"`

  - `"task-budgets-2026-03-13"`

  - `"thinking-display-updates-2026-08-18"`

  - `"mid-conversation-output-config-2026-07-01"`

  - `"thinking-binding-controls-2026-08-01"`

  - `"mid-conversation-system-clear-at-2026-08-21"`

  - `"compact-2026-09-04"`

  - `"inline-tools-2026-09-15"`

  - `"mcp-client-2026-09-15"`

  - `"ce-plugins-2026-09-01"`

  - `"spend-limit-reads-2026-09-26"`

  - `"telemetry-destinations-2026-08-11"`

  - `"webhooks-2026-10-07"`

  - `"admin-user-sign-out-2026-10-08"`

  - `"message-threads-2026-08-12"`

  - `"analytics-usage-cost-2026-08-24"`

  - `"experimental-claude-tag-2026-10-21"`

  - `"admin-ip-allowlist-2026-10-22"`

  - `"ce-claude-code-managed-settings-2026-10-06"`

  - `"ce-connectors-2026-09-16"`

  - `"ce-project-tags-2026-10-09"`

  - `"efs-2026-10-01"`

  - `"google-managed-data-controls-2026-09-01"`

  - `"mcp-client-2026-11-21"`

  - `"platform-efs-attestation-2026-11-05"`

  - `"resumption-2026-10-08"`

  - `"thinking-display-titles-2026-12-01"`

  - `"user-profiles-billing-2026-10-01"`

#### Returns

- `BetaClaudeTagDeletedBundleTarget object`

  Confirms that a Bundle was detached.

  - `type: "bundle_target_deleted"`

  - `bundle_target_id: string`

    The identifier the Bundle Target had.

  - `id: string`

    **Deprecated**: Use `bundle_target_id` instead. It always has the same value as `id`.

    The identifier the Bundle Target had.

#### Errors

Any method can also return the general [HTTP errors](https://platform.claude.com/docs/en/api/errors?sdk=http).

Each code below is the value of `error.details.error_code` in the response body.

- `api_key_scope_missing` (HTTP status 403)

  The API key lacks the scope the request needs: `read:claude_tag` for a read, `write:claude_tag` for a change.

- `claude_tag_writes_not_enabled` (HTTP status 403)

  Changes through the Claude Tag API are not enabled for the organization.

- `compliance_configuration_restricted` (HTTP status 403)

  The organization's compliance configuration does not let Claude Tag store anything new.

- `organization_level_scoped_api_key_required` (HTTP status 403)

  The credential is not a scoped API key that is bound at the organization level.

#### Example

```bash
curl https://api.anthropic.com/v1/organizations/claude_tag/bundles/$BUNDLE_ID/targets/$TARGET_ID \
    -X DELETE \
    -H 'anthropic-version: 2026-10-21' \
    -H 'anthropic-beta: experimental-claude-tag-2026-10-21' \
    -H "Authorization: Bearer $ANTHROPIC_API_KEY"
```

##### Response (200)

```json
{
  "id": "id",
  "bundle_target_id": "bundle_target_id",
  "type": "bundle_target_deleted"
}
```