---
title: Pause Deployment
url: https://platform.claude.com/docs/en/api/beta/deployments/pause
---

# Pause Deployment

**POST** `/v1/deployments/{deployment_id}/pause`

Pause Deployment

## Path parameters

- `deployment_id: string`

  Unique identifier of the deployment to pause.

## Headers

- `"anthropic-version": optional string`

  The version of the Claude API you want to use.

  Read more about versioning and our version history [here](https://platform.claude.com/docs/en/api/versioning?sdk=http).

- `"anthropic-beta": optional array of AnthropicBeta`

  This endpoint is in beta: requests must send `managed-agents-2026-04-01` in this header.

  - `string`

  - `"computer-use-2024-10-22"`

  - `"computer-use-2025-01-24"`

  - `"output-128k-2025-02-19"`

  - `"mcp-client-2025-04-04"`

  - `"mcp-client-2025-11-20"`

  - `"dev-full-thinking-2025-05-14"`

  - `"interleaved-thinking-2025-05-14"`

  - `"code-execution-2025-05-22"`

  - `"context-1m-2025-08-07"`

  - `"context-management-2025-06-27"`

  - `"model-context-window-exceeded-2025-08-26"`

  - `"fast-mode-2026-02-01"`

  - `"output-300k-2026-03-24"`

  - `"user-profiles-2026-03-24"`

  - `"user-profiles-2026-08-18"`

  - `"user-profiles-2026-09-04"`

  - `"advisor-tool-2026-03-01"`

  - `"managed-agents-2026-04-01"`

  - `"dreaming-2026-04-21"`

  - `"thinking-token-count-2026-05-13"`

  - `"server-side-fallback-2026-06-01"`

  - `"server-side-fallback-2026-07-01"`

  - `"fallback-credit-2026-06-01"`

  - `"fallback-credit-2026-07-01"`

  - `"agent-memory-2026-07-22"`

  - `"mid-conversation-tool-changes-2026-07-01"`

  - `"compact-2026-01-12"`

  - `"computer-use-2025-11-24"`

  - `"mcp-tunnels-2026-06-22"`

  - `"structured-outputs-2025-11-13"`

  - `"task-budgets-2026-03-13"`

  - `"thinking-display-updates-2026-08-18"`

  - `"mid-conversation-output-config-2026-07-01"`

  - `"thinking-binding-controls-2026-08-01"`

  - `"mid-conversation-system-clear-at-2026-08-21"`

  - `"compact-2026-09-04"`

  - `"inline-tools-2026-09-15"`

  - `"mcp-client-2026-09-15"`

  - `"ce-plugins-2026-09-01"`

  - `"spend-limit-reads-2026-09-26"`

  - `"telemetry-destinations-2026-08-11"`

  - `"webhooks-2026-10-07"`

  - `"admin-user-sign-out-2026-10-08"`

  - `"message-threads-2026-08-12"`

  - `"analytics-usage-cost-2026-08-24"`

  - `"experimental-claude-tag-2026-10-21"`

  - `"admin-ip-allowlist-2026-10-22"`

  - `"ce-claude-code-managed-settings-2026-10-06"`

  - `"ce-connectors-2026-09-16"`

  - `"ce-project-tags-2026-10-09"`

  - `"efs-2026-10-01"`

  - `"google-managed-data-controls-2026-09-01"`

  - `"mcp-client-2026-11-21"`

  - `"platform-efs-attestation-2026-11-05"`

  - `"resumption-2026-10-08"`

  - `"thinking-display-titles-2026-12-01"`

  - `"user-profiles-billing-2026-10-01"`

- `"anthropic-workspace-id": optional string`

  Optional header to select the Workspace for this request. The value is a Workspace ID (for example, `wrkspc_011CZkZaBF1tNoB5wlCeusgy`).

  Only needed for credentials that can act on more than one Workspace. A credential that belongs to a specific Workspace may omit it; if sent, it must match that Workspace.

## Returns

- `BetaManagedAgentsDeployment object`

  A deployment is a configured instance of an agent — it binds the agent to everything needed to run it autonomously: an environment, credentials, initial events, and an optional schedule.

  - `type: "deployment"`

  - `id: string`

    Unique identifier for this deployment.

  - `agent: BetaManagedAgentsAgentReference`

    Reference to the agent this deployment runs, resolved to a concrete version.

    - `type: "agent"`

    - `id: string`

    - `version: number`

      format: int32

  - `archived_at: string or null`

    Time the deployment was archived. Null if not archived.

    format: date-time

  - `async_tools: BetaManagedAgentsSessionAsyncTools`

    Whether the agent can keep working and respond to messages while its tool calls run. Applies to each session created from this deployment.

    - `BetaManagedAgentsSessionAsyncToolsEnabled object`

      The agent can keep working while its tool calls run.

      - `type: "enabled"`

    - `BetaManagedAgentsSessionAsyncToolsDisabled object`

      The agent waits for the results of its tool calls before resuming work.

      - `type: "disabled"`

  - `created_at: string`

    Time the deployment was created.

    format: date-time

  - `description: string or null`

    Description of what the deployment does.

  - `environment_id: string`

    ID of the `environment` where sessions run.

  - `initial_events: array of BetaManagedAgentsDeploymentInitialEvent`

    Events sent to each session immediately after creation.

    - `BetaManagedAgentsDeploymentUserMessageEvent object`

      A user message sent to the session.

      - `type: "user.message"`

      - `content: array of BetaManagedAgentsTextBlock or BetaManagedAgentsImageBlock or BetaManagedAgentsDocumentBlock or BetaManagedAgentsRedactedBlock`

        Array of content blocks for the user message.

        - `BetaManagedAgentsTextBlock object`

          Regular text content.

          - `type: "text"`

          - `text: string`

            The text content.

            minLength: 1

        - `BetaManagedAgentsImageBlock object`

          Image content specified directly as base64 data or as a reference via a URL.

          - `type: "image"`

          - `source: BetaManagedAgentsBase64ImageSource or BetaManagedAgentsURLImageSource or BetaManagedAgentsFileImageSource`

            The source of the image data.

            - `BetaManagedAgentsBase64ImageSource object`

              Base64-encoded image data.

              - `type: "base64"`

              - `data: string`

                Base64-encoded image data.

                minLength: 1

              - `media_type: string`

                MIME type of the image (e.g., "image/png", "image/jpeg", "image/gif", "image/webp").

                minLength: 1

            - `BetaManagedAgentsURLImageSource object`

              Image referenced by URL.

              - `type: "url"`

              - `url: string`

                URL of the image to fetch.

                minLength: 1

            - `BetaManagedAgentsFileImageSource object`

              Image referenced by file ID.

              - `type: "file"`

              - `file_id: string`

                ID of a previously uploaded file.

                minLength: 1

        - `BetaManagedAgentsDocumentBlock object`

          Document content, either specified directly as base64 data, as text, or as a reference via a URL.

          - `type: "document"`

          - `source: BetaManagedAgentsBase64DocumentSource or BetaManagedAgentsPlainTextDocumentSource or BetaManagedAgentsURLDocumentSource or BetaManagedAgentsFileDocumentSource`

            The source of the document data.

            - `BetaManagedAgentsBase64DocumentSource object`

              Base64-encoded document data.

              - `type: "base64"`

              - `data: string`

                Base64-encoded document data.

                minLength: 1

              - `media_type: string`

                MIME type of the document (e.g., "application/pdf").

                minLength: 1

            - `BetaManagedAgentsPlainTextDocumentSource object`

              Plain text document content.

              - `type: "text"`

              - `data: string`

                The plain text content.

                minLength: 1

              - `media_type: "text/plain"`

                MIME type of the text content. Must be "text/plain".

            - `BetaManagedAgentsURLDocumentSource object`

              Document referenced by URL.

              - `type: "url"`

              - `url: string`

                URL of the document to fetch.

                minLength: 1

            - `BetaManagedAgentsFileDocumentSource object`

              Document referenced by file ID.

              - `type: "file"`

              - `file_id: string`

                ID of a previously uploaded file.

                minLength: 1

          - `context: optional string or null`

            Additional context about the document for the model.

          - `title: optional string or null`

            The title of the document.

        - `BetaManagedAgentsRedactedBlock object`

          Placeholder for content withheld by Anthropic model policy.

          - `type: "redacted"`

    - `BetaManagedAgentsDeploymentUserDefineOutcomeEvent object`

      An outcome the agent should work toward. The agent begins work on receipt.

      - `type: "user.define_outcome"`

      - `description: string`

        What the agent should produce. This is the task specification.

      - `rubric: BetaManagedAgentsFileRubric or BetaManagedAgentsTextRubric`

        How to grade the outcome. Text or file reference.

        - `BetaManagedAgentsFileRubric object`

          Rubric referenced by a file uploaded via the Files API.

          - `type: "file"`

          - `file_id: string`

            ID of the rubric file.

        - `BetaManagedAgentsTextRubric object`

          Rubric content provided inline as text.

          - `type: "text"`

          - `content: string`

            Rubric content. Plain text or markdown — the grader treats it as freeform text.

      - `max_iterations: optional number or null`

        Eval→revision cycles before giving up. Default 3, max 20.

        format: int32

    - `BetaManagedAgentsDeploymentSystemMessageEvent object`

      Privileged context for the accompanying turn and all subsequent turns, appended to the session's system context as a `role: "system"` turn rather than replacing the top-level system prompt.

      - `type: "system.message"`

      - `content: array of BetaManagedAgentsSystemContentBlock`

        System content blocks to append. Text-only.

        - `type: "text"`

        - `text: string`

          The text content.

          minLength: 1

  - `metadata: map[string]`

    Arbitrary key-value metadata. Maximum 16 pairs.

  - `name: string`

    Human-readable name.

  - `paused_reason: BetaManagedAgentsDeploymentPausedReason or null`

    Why the deployment is `paused`. Non-null exactly when `status` is `paused`; null otherwise.

    - `BetaManagedAgentsManualDeploymentPausedReason object`

      The caller invoked the pause endpoint on the deployment.

      - `type: "manual"`

    - `BetaManagedAgentsErrorDeploymentPausedReason object`

      A scheduled fire recorded a failed run whose error auto-pauses the deployment.

      - `type: "error"`

      - `error: BetaManagedAgentsDeploymentPausedReasonErrorObject`

        The failed run's error.

        - `BetaManagedAgentsEnvironmentArchivedDeploymentPausedReasonErrorObject object`

          The deployment's environment was archived.

          - `type: "environment_archived_error"`

        - `BetaManagedAgentsAgentArchivedDeploymentPausedReasonErrorObject object`

          The deployment's agent was archived.

          - `type: "agent_archived_error"`

        - `BetaManagedAgentsEnvironmentNotFoundDeploymentPausedReasonErrorObject object`

          The deployment's environment no longer exists.

          - `type: "environment_not_found_error"`

        - `BetaManagedAgentsVaultNotFoundDeploymentPausedReasonErrorObject object`

          A vault referenced by the deployment no longer exists.

          - `type: "vault_not_found_error"`

        - `BetaManagedAgentsFileNotFoundDeploymentPausedReasonErrorObject object`

          A file resource referenced by the deployment no longer exists.

          - `type: "file_not_found_error"`

        - `BetaManagedAgentsSessionResourceNotFoundDeploymentPausedReasonErrorObject object`

          A referenced resource no longer exists and its kind was not reported.

          - `type: "session_resource_not_found_error"`

        - `BetaManagedAgentsWorkspaceArchivedDeploymentPausedReasonErrorObject object`

          The deployment's workspace was archived.

          - `type: "workspace_archived_error"`

        - `BetaManagedAgentsOrganizationDisabledDeploymentPausedReasonErrorObject object`

          The deployment's organization is disabled.

          - `type: "organization_disabled_error"`

        - `BetaManagedAgentsMemoryStoreArchivedDeploymentPausedReasonErrorObject object`

          A memory store referenced by the deployment is archived.

          - `type: "memory_store_archived_error"`

        - `BetaManagedAgentsSkillNotFoundDeploymentPausedReasonErrorObject object`

          A skill referenced by the deployment's agent no longer exists.

          - `type: "skill_not_found_error"`

        - `BetaManagedAgentsVaultArchivedDeploymentPausedReasonErrorObject object`

          A vault referenced by the deployment is archived.

          - `type: "vault_archived_error"`

        - `BetaManagedAgentsUnknownDeploymentPausedReasonErrorObject object`

          An unrecognized error auto-paused the deployment. A fallback variant; matches a run whose `error.type` is `unknown_error`.

          - `type: "unknown_error"`

        - `BetaManagedAgentsSelfHostedResourcesUnsupportedDeploymentPausedReasonErrorObject object`

          The deployment configures resources, but its environment is self-hosted and cannot mount them.

          - `type: "self_hosted_resources_unsupported_error"`

        - `BetaManagedAgentsMCPEgressBlockedDeploymentPausedReasonErrorObject object`

          An MCP server host used by the deployment's agent is blocked by the environment's network policy.

          - `type: "mcp_egress_blocked_error"`

  - `resources: array of BetaManagedAgentsSessionResourceConfig`

    Resources attached to sessions created from this deployment. Echoes the input minus write-only credentials.

    - `BetaManagedAgentsGitHubRepositoryResourceConfig object`

      A GitHub repository mounted into each session's container. The authorization token is write-only and never returned.

      - `type: "github_repository"`

      - `url: string`

        Github URL of the repository

      - `checkout: optional BetaManagedAgentsBranchCheckout or BetaManagedAgentsCommitCheckout or null`

        Branch or commit to check out. Defaults to the repository's default branch.

        - `BetaManagedAgentsBranchCheckout object`

          - `type: "branch"`

          - `name: string`

            Branch name to check out.

            minLength: 1, maxLength: 255

        - `BetaManagedAgentsCommitCheckout object`

          - `type: "commit"`

          - `sha: string`

            Full commit SHA to check out.

            minLength: 7, maxLength: 64, pattern: ^[0-9a-fA-F]+$

      - `mount_path: optional string or null`

        Mount path in the container. Defaults to `/workspace/<repo-name>`.

    - `BetaManagedAgentsFileResourceConfig object`

      A file mounted into each session's container.

      - `type: "file"`

      - `file_id: string`

        ID of a previously uploaded file.

      - `mount_path: optional string or null`

        Mount path in the container. Defaults to `/mnt/session/uploads/<file_id>`.

    - `BetaManagedAgentsMemoryStoreResourceConfig object`

      A memory store attached to each session created from this deployment.

      - `type: "memory_store"`

      - `memory_store_id: string`

        The memory store ID (memstore_...). Must belong to the caller's organization and workspace.

      - `access: optional "read_write" or "read_only" or null`

        Access mode for the mounted store. Defaults to `read_write`. `read_only` mounts the store as a read-only filesystem.

        - `"read_write"`

        - `"read_only"`

      - `instructions: optional string or null`

        Per-attachment guidance for the agent on how to use this store. Rendered into the memory section of the system prompt. Max 4096 chars.

  - `schedule: BetaManagedAgentsSchedule or null`

    Recurring cron schedule. Presence enables scheduled execution; null means manual-only. Includes computed timestamps (next fire times, last run) on the cron variant.

    - `type: "cron"`

    - `expression: string`

      5-field POSIX cron expression: minute hour day-of-month month day-of-week (e.g., "0 9 * * 1-5" for weekdays at 9am). Day-of-week is 0-7 where 0 and 7 both mean Sunday. Extended cron syntax - seconds or year fields, and the special characters L, W, #, and ? - is not supported, nor are predefined shortcuts (@daily).

      minLength: 1, maxLength: 256

    - `timezone: string`

      IANA timezone identifier (e.g., "America/Los_Angeles", "UTC").

      minLength: 1

    - `last_run_at: optional string or null`

      Time the most recent scheduled run actually started. Null until one completes; preserved after the deployment is archived. Manual runs do not update this.

      format: date-time

    - `upcoming_runs_at: optional array of string`

      Up to 5 timestamps of upcoming cron occurrences. Non-empty for active and paused deployments (reflects what the schedule would do if unpaused); empty once the deployment is archived (`archived_at` set). Each fire is offset by a small per-schedule jitter, so a run will actually start at or shortly after its listed time.

  - `status: BetaManagedAgentsDeploymentStatus`

    Computed status of the deployment: `active` or `paused`. Archived deployments report `active` with `archived_at` set.

    - `"active"`

      The deployment is active and can run sessions. Archived deployments also report this status; check `archived_at` to distinguish them.

    - `"paused"`

      The deployment is paused. Autonomous triggers are suppressed; manual runs are still permitted.

  - `updated_at: string`

    Time the deployment was last updated.

    format: date-time

  - `vault_ids: array of string`

    Vault IDs supplying stored credentials for sessions created from this deployment.

  - `budget: optional BetaManagedAgentsBudgetLimit or null`

    Spend ceiling stamped onto each session created from this deployment. Absent when no budget is set.

    - `type: "limit"`

    - `max_list_cost: BetaMonetaryAmount`

      Maximum list cost the session may accrue. List price is used regardless of any negotiated discount, so the cap fires at or before the actual charge.

      - `amount: string`

        Amount in minor units of the currency, as an integer decimal string with no leading zeros: "2500" is $25.00 and "50" is fifty cents. A string rather than a number so no float rounding is ever applied.

        maxLength: 19, pattern: ^(0|[1-9]\d*)$

      - `currency: BetaCurrency`

        Uppercase ISO-4217 currency code. `USD` is the only currency currently supported; the accepted set is closed and grows only when a new currency is priced.

## Example

```bash
curl https://api.anthropic.com/v1/deployments/$DEPLOYMENT_ID/pause \
    -X POST \
    -H 'Content-Length: 0' \
    -H 'anthropic-version: 2026-10-21' \
    -H 'anthropic-beta: managed-agents-2026-04-01' \
    -H "Authorization: Bearer $ANTHROPIC_API_KEY"
```

### Response (200)

```json
{
  "id": "depl_011CZkZcDH3vPqd7xnEfwTai",
  "agent": {
    "id": "agent_011CZkYpogX7uDKUyvBTophP",
    "type": "agent",
    "version": 1
  },
  "archived_at": null,
  "async_tools": {
    "type": "disabled"
  },
  "created_at": "2026-03-15T10:00:00Z",
  "description": "Compiles yesterday's orders into a report every weekday morning.",
  "environment_id": "env_011CZkZ9X2dpNyB7HsEFoRfW",
  "initial_events": [
    {
      "content": [
        {
          "text": "Compile yesterday's orders into report.md.",
          "type": "text"
        }
      ],
      "type": "user.message"
    }
  ],
  "metadata": {},
  "name": "Daily order report",
  "paused_reason": null,
  "resources": [],
  "schedule": {
    "expression": "0 9 * * 1-5",
    "timezone": "America/Los_Angeles",
    "type": "cron",
    "last_run_at": "2026-03-16T16:00:09Z",
    "upcoming_runs_at": [
      "2026-03-17T16:00:00Z",
      "2026-03-18T16:00:00Z"
    ]
  },
  "status": "active",
  "type": "deployment",
  "updated_at": "2026-03-15T10:00:00Z",
  "vault_ids": [
    "vlt_011CZkZDLs7fYzm1hXNPeRjv"
  ],
  "budget": {
    "max_list_cost": {
      "amount": "2500",
      "currency": "USD"
    },
    "type": "limit"
  }
}
```

## Example (Claude Platform on AWS)

```bash
curl https://aws-external-anthropic.$AWS_REGION.api.aws/v1/deployments/$DEPLOYMENT_ID/pause \
    -X POST \
    -H 'anthropic-version: 2026-10-21' \
    -H 'anthropic-beta: managed-agents-2026-04-01' \
    --aws-sigv4 "aws:amz:$AWS_REGION:aws-external-anthropic" \
    --user "$AWS_ACCESS_KEY_ID:$AWS_SECRET_ACCESS_KEY" \
    -H "x-amz-security-token: $AWS_SESSION_TOKEN" \
    -H "anthropic-workspace-id: $ANTHROPIC_AWS_WORKSPACE_ID"
```

## Example (Google Cloud, Anthropic managed)

```bash
curl https://claude.googleapis.com/v1/projects/$ANTHROPIC_GOOGLE_CLOUD_PROJECT/locations/global/workspaces/$ANTHROPIC_GOOGLE_CLOUD_WORKSPACE_ID/invoke/v1/deployments/$DEPLOYMENT_ID/pause \
    -X POST \
    -H 'Content-Length: 0' \
    -H 'anthropic-version: 2026-10-21' \
    -H 'anthropic-beta: managed-agents-2026-04-01' \
    -H "Authorization: Bearer $(gcloud auth application-default print-access-token)"
```