---
title: Permissions
url: https://platform.claude.com/docs/en/api/beta/organization/rbac_roles/permissions
---

# Permissions

## List RBAC Role Permissions

**GET** `/v1/organizations/rbac_roles/{rbac_role_id}/permissions`

List the permissions an RBAC Role grants.

The RBAC Roles API is available to Claude Enterprise organizations only.

### Path parameters

- `rbac_role_id: string`

  ID of the RBAC Role.

### Query parameters

- `limit: optional number`

  Number of items to return per page.

  Defaults to `20`. Ranges from `1` to `1000`.

  default: 20, minimum: 1, maximum: 1000

- `page: optional string`

  Optionally set to the `next_page` token from the previous response.

### Headers

- `"anthropic-version": optional string`

  The version of the Claude API you want to use.

  Read more about versioning and our version history [here](https://platform.claude.com/docs/en/api/versioning?sdk=http).

### Returns

- `data: array of BetaRBACRolePermission`

  - `type: "rbac_role_permission"`

    Object type.

    For RBAC Role Permissions, this is always `"rbac_role_permission"`.

    default: rbac_role_permission

  - `action: string`

    Action the permission grants on the resource.

    The vocabulary follows the resource: an `organization` grant carries a
    product-feature entitlement (for example `chat`), an admin-panel
    permission entitlement (`permission_*`), or a blanket capability-access
    mode — `capability_access_all` grants every product-feature entitlement
    except `inference_hooks_inspection`, which a role holds only through its
    own row, and `capability_access_all_ga` grants the subset of those for
    stable features as it stands at permission-check time; neither mode grants
    model-access entitlements. A consumer enumerating a role's per-feature grants should
    treat a blanket row as granting every product-feature entitlement it
    covers, or it will under-report the role's effective access. A `connector_tool` grant carries
    a tool-access action (`use` or `always_allow`); a `connector_scope` grant
    carries the scope action `grant` (the role may receive the named OAuth
    scope when tokens are minted for the connector); `connector` and
    `all_connectors` grants carry a tool-access action, the scope action, or
    an authentication-method action (`interactive` or `managed`).

  - `resource: BetaRBACOrganizationPermissionResource or BetaRBACConnectorToolPermissionResource or BetaRBACConnectorScopePermissionResource or 2 more`

    What the permission applies to.

    A tagged union: `type` names the kind of resource and determines which
    identifier fields are present.

    - `BetaRBACOrganizationPermissionResource object`

      - `type: "organization"`

        Kind of resource the permission applies to.

        default: organization

      - `organization_id: string`

        UUID of the organization the permission applies to.

    - `BetaRBACConnectorToolPermissionResource object`

      - `type: "connector_tool"`

        Kind of resource the permission applies to.

        default: connector_tool

      - `connector_id: string`

        ID of the connector the permission applies to.

      - `tool_name: string`

        Published name of the connector tool the permission applies to.

        When the published name contains characters outside `[a-zA-Z0-9_-]` (or
        collides with a reserved form), it is server-encoded into a stable
        `{prefix}_{32-hex}` form — a shortened readable prefix of the name plus
        a hash — from which the published name is not recoverable.

    - `BetaRBACConnectorScopePermissionResource object`

      - `type: "connector_scope"`

        Kind of resource the permission applies to.

        default: connector_scope

      - `connector_id: string`

        ID of the connector the permission applies to.

      - `scope: string`

        OAuth scope the permission names — the role may receive this scope when
        tokens are minted for the connector.

        Subject to the same encoding rule as `tool_name`: a scope containing
        characters outside `[a-zA-Z0-9_-]` (or colliding with a reserved form)
        appears server-encoded in a stable `{prefix}_{32-hex}` form. OAuth
        scopes routinely contain `:` and `/`, so most appear encoded.

    - `BetaRBACConnectorPermissionResource object`

      - `type: "connector"`

        Kind of resource the permission applies to.

        default: connector

      - `connector_id: string`

        ID of the connector the permission applies to.

    - `BetaRBACAllConnectorsPermissionResource object`

      - `type: "all_connectors"`

        Kind of resource the permission applies to.

        default: all_connectors

- `has_more: boolean`

  Indicates whether there are more results beyond this page.

- `next_page: string or null`

  Opaque cursor for the next page. Pass as the `page` parameter on the next
  request.

### Errors

Any method can also return the general [HTTP errors](https://platform.claude.com/docs/en/api/errors?sdk=http).

Each code below is the value of `error.details.error_code` in the response body.

- `organization_type_not_supported` (HTTP status 400)

  The endpoint does not support the organization's type. Each endpoint's description says which organization types it supports.

- `parent_organization_required` (HTTP status 400)

  The endpoint serves only organizations that belong to a parent organization, and this organization belongs to none.

- `rbac_role_not_found` (HTTP status 404)

  No RBAC Role with this ID was found.

### Example

```bash
curl https://api.anthropic.com/v1/organizations/rbac_roles/$RBAC_ROLE_ID/permissions \
    -H 'anthropic-version: 2026-10-21' \
    -H "Authorization: Bearer $ANTHROPIC_API_KEY"
```

#### Response (200)

```json
{
  "data": [
    {
      "action": "use",
      "resource": {
        "organization_id": "3c4f5e6d-7a8b-49c0-9d1e-2f3a4b5c6d7e",
        "type": "organization"
      },
      "type": "rbac_role_permission"
    }
  ],
  "has_more": true,
  "next_page": "eyJjdXJzb3IiOiAicmJhY19yb2xlXzAxIn0"
}
```

## Domain types

### Beta RBAC All Connectors Permission Resource

- `BetaRBACAllConnectorsPermissionResource object`

  - `type: "all_connectors"`

    Kind of resource the permission applies to.

    default: all_connectors

### Beta RBAC Connector Permission Resource

- `BetaRBACConnectorPermissionResource object`

  - `type: "connector"`

    Kind of resource the permission applies to.

    default: connector

  - `connector_id: string`

    ID of the connector the permission applies to.

### Beta RBAC Connector Scope Permission Resource

- `BetaRBACConnectorScopePermissionResource object`

  - `type: "connector_scope"`

    Kind of resource the permission applies to.

    default: connector_scope

  - `connector_id: string`

    ID of the connector the permission applies to.

  - `scope: string`

    OAuth scope the permission names — the role may receive this scope when
    tokens are minted for the connector.

    Subject to the same encoding rule as `tool_name`: a scope containing
    characters outside `[a-zA-Z0-9_-]` (or colliding with a reserved form)
    appears server-encoded in a stable `{prefix}_{32-hex}` form. OAuth
    scopes routinely contain `:` and `/`, so most appear encoded.

### Beta RBAC Connector Tool Permission Resource

- `BetaRBACConnectorToolPermissionResource object`

  - `type: "connector_tool"`

    Kind of resource the permission applies to.

    default: connector_tool

  - `connector_id: string`

    ID of the connector the permission applies to.

  - `tool_name: string`

    Published name of the connector tool the permission applies to.

    When the published name contains characters outside `[a-zA-Z0-9_-]` (or
    collides with a reserved form), it is server-encoded into a stable
    `{prefix}_{32-hex}` form — a shortened readable prefix of the name plus
    a hash — from which the published name is not recoverable.

### Beta RBAC Organization Permission Resource

- `BetaRBACOrganizationPermissionResource object`

  - `type: "organization"`

    Kind of resource the permission applies to.

    default: organization

  - `organization_id: string`

    UUID of the organization the permission applies to.

### Beta RBAC Role Permission

- `BetaRBACRolePermission object`

  - `type: "rbac_role_permission"`

    Object type.

    For RBAC Role Permissions, this is always `"rbac_role_permission"`.

    default: rbac_role_permission

  - `action: string`

    Action the permission grants on the resource.

    The vocabulary follows the resource: an `organization` grant carries a
    product-feature entitlement (for example `chat`), an admin-panel
    permission entitlement (`permission_*`), or a blanket capability-access
    mode — `capability_access_all` grants every product-feature entitlement
    except `inference_hooks_inspection`, which a role holds only through its
    own row, and `capability_access_all_ga` grants the subset of those for
    stable features as it stands at permission-check time; neither mode grants
    model-access entitlements. A consumer enumerating a role's per-feature grants should
    treat a blanket row as granting every product-feature entitlement it
    covers, or it will under-report the role's effective access. A `connector_tool` grant carries
    a tool-access action (`use` or `always_allow`); a `connector_scope` grant
    carries the scope action `grant` (the role may receive the named OAuth
    scope when tokens are minted for the connector); `connector` and
    `all_connectors` grants carry a tool-access action, the scope action, or
    an authentication-method action (`interactive` or `managed`).

  - `resource: BetaRBACOrganizationPermissionResource or BetaRBACConnectorToolPermissionResource or BetaRBACConnectorScopePermissionResource or 2 more`

    What the permission applies to.

    A tagged union: `type` names the kind of resource and determines which
    identifier fields are present.

    - `BetaRBACOrganizationPermissionResource object`

      - `type: "organization"`

        Kind of resource the permission applies to.

        default: organization

      - `organization_id: string`

        UUID of the organization the permission applies to.

    - `BetaRBACConnectorToolPermissionResource object`

      - `type: "connector_tool"`

        Kind of resource the permission applies to.

        default: connector_tool

      - `connector_id: string`

        ID of the connector the permission applies to.

      - `tool_name: string`

        Published name of the connector tool the permission applies to.

        When the published name contains characters outside `[a-zA-Z0-9_-]` (or
        collides with a reserved form), it is server-encoded into a stable
        `{prefix}_{32-hex}` form — a shortened readable prefix of the name plus
        a hash — from which the published name is not recoverable.

    - `BetaRBACConnectorScopePermissionResource object`

      - `type: "connector_scope"`

        Kind of resource the permission applies to.

        default: connector_scope

      - `connector_id: string`

        ID of the connector the permission applies to.

      - `scope: string`

        OAuth scope the permission names — the role may receive this scope when
        tokens are minted for the connector.

        Subject to the same encoding rule as `tool_name`: a scope containing
        characters outside `[a-zA-Z0-9_-]` (or colliding with a reserved form)
        appears server-encoded in a stable `{prefix}_{32-hex}` form. OAuth
        scopes routinely contain `:` and `/`, so most appear encoded.

    - `BetaRBACConnectorPermissionResource object`

      - `type: "connector"`

        Kind of resource the permission applies to.

        default: connector

      - `connector_id: string`

        ID of the connector the permission applies to.

    - `BetaRBACAllConnectorsPermissionResource object`

      - `type: "all_connectors"`

        Kind of resource the permission applies to.

        default: all_connectors