---
title: Plugin Marketplaces
url: https://platform.claude.com/docs/en/api/beta/organization/plugin_marketplaces
---

# Plugin Marketplaces

## List Plugin Marketplaces

**GET** `/v1/organizations/plugin_marketplaces`

List the plugin marketplaces Plugins live in, newest first: the organization's own
and its members' personal ones.

Plugin marketplaces are created, connected to a repository and deleted in
claude.ai, not through this API. The organization's library marketplace, the
organization-owned `manual` marketplace that uploads go to when no marketplace is
named, is created the first time something is put in it and is listed from then on.

**Accepted credentials:** an Admin API key with the `read:plugins` or `read:org_audit` scope, or a Compliance Access Key with the `read:compliance_org_data` scope. That scope is accepted only while the Compliance API is enabled.

**Rate limit:** 300 requests per minute for the organization the key was created in (the parent organization, if the key has no organization of its own), shared by all Plugins API `GET` and validation requests.

The `anthropic-beta: ce-plugins-2026-09-01` header is accepted but not required. A request without it must send `anthropic-version`. The Plugins API is available to Claude Enterprise organizations only. It is not available to Claude Platform (Claude Console) organizations, or to organizations with HIPAA readiness enabled.

### Query parameters

- `limit: optional number`

  Number of items to return per page.

  Defaults to `20`. Ranges from `1` to `1000`.

  default: 20, minimum: 1, maximum: 1000

- `organization_id: optional string`

  For a `read:org_audit` or `read:compliance_org_data` key created for all of a parent organization's linked organizations: a child organization of that parent to read instead of the organization the key was created in, given as the organization's UUID or its `org_`-prefixed ID. A value that is neither returns a 400; an organization that is not a child of the key's parent, or where the Plugins API is not available, returns a 404. Any other key may pass only its own organization's ID here; another organization returns a 404. A key with no organization of its own must always pass `organization_id`.

- `owner_type: optional BetaPluginOwnerType`

  `organization` for the organization's plugin marketplaces, `user` for members' personal plugin marketplaces.

  - `"organization"`

  - `"user"`

- `page: optional string`

  Optionally set to the `next_page` token from the previous response.

  maxLength: 2048

- `source: optional BetaPluginMarketplaceSource`

  Only plugin marketplaces with this `source`: `manual` for those whose Plugins are uploaded; `github`, `gitlab` or `public_git` for those synchronized from a Git repository. `directory` (Anthropic's catalog) is never listed here.

  - `"directory"`

  - `"github"`

  - `"gitlab"`

  - `"manual"`

  - `"public_git"`

### Headers

- `"anthropic-version": optional string`

  The version of the Claude API you want to use.

  Read more about versioning and our version history [here](https://platform.claude.com/docs/en/api/versioning?sdk=http).

- `"anthropic-beta": optional array of AnthropicBeta`

  Optional header to specify the beta version(s) you want to use.

  - `string`

  - `"computer-use-2024-10-22"`

  - `"computer-use-2025-01-24"`

  - `"output-128k-2025-02-19"`

  - `"mcp-client-2025-04-04"`

  - `"mcp-client-2025-11-20"`

  - `"dev-full-thinking-2025-05-14"`

  - `"interleaved-thinking-2025-05-14"`

  - `"code-execution-2025-05-22"`

  - `"context-1m-2025-08-07"`

  - `"context-management-2025-06-27"`

  - `"model-context-window-exceeded-2025-08-26"`

  - `"fast-mode-2026-02-01"`

  - `"output-300k-2026-03-24"`

  - `"user-profiles-2026-03-24"`

  - `"user-profiles-2026-08-18"`

  - `"user-profiles-2026-09-04"`

  - `"advisor-tool-2026-03-01"`

  - `"managed-agents-2026-04-01"`

  - `"dreaming-2026-04-21"`

  - `"thinking-token-count-2026-05-13"`

  - `"server-side-fallback-2026-06-01"`

  - `"server-side-fallback-2026-07-01"`

  - `"fallback-credit-2026-06-01"`

  - `"fallback-credit-2026-07-01"`

  - `"agent-memory-2026-07-22"`

  - `"mid-conversation-tool-changes-2026-07-01"`

  - `"compact-2026-01-12"`

  - `"computer-use-2025-11-24"`

  - `"mcp-tunnels-2026-06-22"`

  - `"structured-outputs-2025-11-13"`

  - `"task-budgets-2026-03-13"`

  - `"thinking-display-updates-2026-08-18"`

  - `"mid-conversation-output-config-2026-07-01"`

  - `"thinking-binding-controls-2026-08-01"`

  - `"mid-conversation-system-clear-at-2026-08-21"`

  - `"compact-2026-09-04"`

  - `"inline-tools-2026-09-15"`

  - `"mcp-client-2026-09-15"`

  - `"ce-plugins-2026-09-01"`

  - `"spend-limit-reads-2026-09-26"`

  - `"telemetry-destinations-2026-08-11"`

  - `"webhooks-2026-10-07"`

  - `"admin-user-sign-out-2026-10-08"`

  - `"message-threads-2026-08-12"`

  - `"analytics-usage-cost-2026-08-24"`

  - `"experimental-claude-tag-2026-10-21"`

  - `"admin-ip-allowlist-2026-10-22"`

  - `"ce-claude-code-managed-settings-2026-10-06"`

  - `"ce-connectors-2026-09-16"`

  - `"ce-project-tags-2026-10-09"`

  - `"efs-2026-10-01"`

  - `"google-managed-data-controls-2026-09-01"`

  - `"mcp-client-2026-11-21"`

  - `"platform-efs-attestation-2026-11-05"`

  - `"resumption-2026-10-08"`

  - `"thinking-display-titles-2026-12-01"`

  - `"user-profiles-billing-2026-10-01"`

### Returns

- `data: array of BetaPluginMarketplace`

  - `type: "plugin_marketplace"`

    Always `plugin_marketplace`.

    default: plugin_marketplace

  - `id: string`

    The plugin marketplace's ID, prefixed `marketplace_`.

  - `created_at: string`

    RFC 3339.

    format: date-time

  - `default_installation_preference: BetaPluginInstallationPreference or null`

    Organization plugin marketplace: the organization-wide setting every Plugin in it with no setting of its own gets. Null for a member's personal plugin marketplace. One of `required`, `auto_install`, `available`, `not_available`; a value this API does not yet name is returned as stored.

    - `"auto_install"`

    - `"available"`

    - `"not_available"`

    - `"required"`

  - `last_sync_ended_at: string or null`

    RFC 3339. When the most recent synchronization attempt to finish did so, whatever its outcome; for a repository plugin marketplace no synchronization has run on yet, when it was created. Null for a plugin marketplace that is not synchronized from a repository.

    format: date-time

  - `last_sync_read_sha: string or null`

    The commit the last synchronization attempt that reached the repository read, whether or not its content was then accepted (see `sync_status`); an attempt that ends `failed_auth` or `failed_transient` leaves it unchanged. Null until an attempt has first read the repository, and for a plugin marketplace that is not synchronized from a repository.

  - `name: string`

    Fixed for the plugin marketplace's lifetime.

  - `owner: BetaPluginOwner`

    The organization, or the member whose personal plugin marketplace it is.

    - `BetaPluginOwnerOrganization object`

      - `type: "organization"`

        The Plugin lives in a plugin marketplace the organization owns.

        default: organization

    - `BetaPluginOwnerUser object`

      - `type: "user"`

        The Plugin lives in one member's personal plugin marketplace.

        default: user

      - `user_id: string`

        The member's User ID.

  - `source: BetaPluginMarketplaceSource`

    Where the plugin marketplace's Plugins come from: `manual` when they are uploaded; `github`, `gitlab` or `public_git` when they are synchronized from the Git repository the owner connected, into which nothing can be uploaded; `directory` is Anthropic's own catalog, which this API does not list. A value this API does not yet name is returned as stored.

    - `"directory"`

    - `"github"`

    - `"gitlab"`

    - `"manual"`

    - `"public_git"`

  - `sync_status: "failed_auth" or "failed_content" or "failed_limits" or 3 more or null`

    Outcome of the plugin marketplace's most recent synchronization: one of `success`, `in_progress`, `failed_content`, `failed_transient`, `failed_auth`, `failed_limits`; a value this API does not yet name is returned as stored. Null until a synchronization is first attempted — so always for a `manual` plugin marketplace.

    - `"failed_auth"`

    - `"failed_content"`

    - `"failed_limits"`

    - `"failed_transient"`

    - `"in_progress"`

    - `"success"`

- `next_page: string or null`

  Token to provide in as `page` in the subsequent request to retrieve the next page of data.

### Example

```bash
curl https://api.anthropic.com/v1/organizations/plugin_marketplaces \
    -H 'anthropic-version: 2026-10-21' \
    -H "Authorization: Bearer $ANTHROPIC_API_KEY"
```

#### Response (200)

```json
{
  "data": [
    {
      "id": "marketplace_01HxQ3v9KpZ2mTn8RwLc4Ys7",
      "created_at": "2026-03-14T09:26:53.589793Z",
      "default_installation_preference": "auto_install",
      "last_sync_ended_at": "2026-03-14T09:26:53.589793Z",
      "last_sync_read_sha": "9fceb02d0ae598e95dc970b74767f19372d61af8",
      "name": "engineering-tools",
      "owner": {
        "type": "organization"
      },
      "source": "directory",
      "sync_status": "success",
      "type": "plugin_marketplace"
    }
  ],
  "next_page": "page_MjAyNi0wOS0xNlQxNDowNTowOVo"
}
```

## Get Plugin Marketplace

**GET** `/v1/organizations/plugin_marketplaces/{marketplace_id}`

Retrieve a plugin marketplace by ID.

**Accepted credentials:** an Admin API key with the `read:plugins` or `read:org_audit` scope, or a Compliance Access Key with the `read:compliance_org_data` scope. That scope is accepted only while the Compliance API is enabled.

**Rate limit:** 300 requests per minute for the organization the key was created in (the parent organization, if the key has no organization of its own), shared by all Plugins API `GET` and validation requests.

The `anthropic-beta: ce-plugins-2026-09-01` header is accepted but not required. A request without it must send `anthropic-version`. The Plugins API is available to Claude Enterprise organizations only. It is not available to Claude Platform (Claude Console) organizations, or to organizations with HIPAA readiness enabled.

### Path parameters

- `marketplace_id: string`

  ID of the plugin marketplace (prefixed `marketplace_`).

### Query parameters

- `organization_id: optional string`

  For a `read:org_audit` or `read:compliance_org_data` key created for all of a parent organization's linked organizations: a child organization of that parent to read instead of the organization the key was created in, given as the organization's UUID or its `org_`-prefixed ID. A value that is neither returns a 400; an organization that is not a child of the key's parent, or where the Plugins API is not available, returns a 404. Any other key may pass only its own organization's ID here; another organization returns a 404. A key with no organization of its own must always pass `organization_id`.

### Headers

- `"anthropic-version": optional string`

  The version of the Claude API you want to use.

  Read more about versioning and our version history [here](https://platform.claude.com/docs/en/api/versioning?sdk=http).

- `"anthropic-beta": optional array of AnthropicBeta`

  Optional header to specify the beta version(s) you want to use.

  - `string`

  - `"computer-use-2024-10-22"`

  - `"computer-use-2025-01-24"`

  - `"output-128k-2025-02-19"`

  - `"mcp-client-2025-04-04"`

  - `"mcp-client-2025-11-20"`

  - `"dev-full-thinking-2025-05-14"`

  - `"interleaved-thinking-2025-05-14"`

  - `"code-execution-2025-05-22"`

  - `"context-1m-2025-08-07"`

  - `"context-management-2025-06-27"`

  - `"model-context-window-exceeded-2025-08-26"`

  - `"fast-mode-2026-02-01"`

  - `"output-300k-2026-03-24"`

  - `"user-profiles-2026-03-24"`

  - `"user-profiles-2026-08-18"`

  - `"user-profiles-2026-09-04"`

  - `"advisor-tool-2026-03-01"`

  - `"managed-agents-2026-04-01"`

  - `"dreaming-2026-04-21"`

  - `"thinking-token-count-2026-05-13"`

  - `"server-side-fallback-2026-06-01"`

  - `"server-side-fallback-2026-07-01"`

  - `"fallback-credit-2026-06-01"`

  - `"fallback-credit-2026-07-01"`

  - `"agent-memory-2026-07-22"`

  - `"mid-conversation-tool-changes-2026-07-01"`

  - `"compact-2026-01-12"`

  - `"computer-use-2025-11-24"`

  - `"mcp-tunnels-2026-06-22"`

  - `"structured-outputs-2025-11-13"`

  - `"task-budgets-2026-03-13"`

  - `"thinking-display-updates-2026-08-18"`

  - `"mid-conversation-output-config-2026-07-01"`

  - `"thinking-binding-controls-2026-08-01"`

  - `"mid-conversation-system-clear-at-2026-08-21"`

  - `"compact-2026-09-04"`

  - `"inline-tools-2026-09-15"`

  - `"mcp-client-2026-09-15"`

  - `"ce-plugins-2026-09-01"`

  - `"spend-limit-reads-2026-09-26"`

  - `"telemetry-destinations-2026-08-11"`

  - `"webhooks-2026-10-07"`

  - `"admin-user-sign-out-2026-10-08"`

  - `"message-threads-2026-08-12"`

  - `"analytics-usage-cost-2026-08-24"`

  - `"experimental-claude-tag-2026-10-21"`

  - `"admin-ip-allowlist-2026-10-22"`

  - `"ce-claude-code-managed-settings-2026-10-06"`

  - `"ce-connectors-2026-09-16"`

  - `"ce-project-tags-2026-10-09"`

  - `"efs-2026-10-01"`

  - `"google-managed-data-controls-2026-09-01"`

  - `"mcp-client-2026-11-21"`

  - `"platform-efs-attestation-2026-11-05"`

  - `"resumption-2026-10-08"`

  - `"thinking-display-titles-2026-12-01"`

  - `"user-profiles-billing-2026-10-01"`

### Returns

- `BetaPluginMarketplace object`

  - `type: "plugin_marketplace"`

    Always `plugin_marketplace`.

    default: plugin_marketplace

  - `id: string`

    The plugin marketplace's ID, prefixed `marketplace_`.

  - `created_at: string`

    RFC 3339.

    format: date-time

  - `default_installation_preference: BetaPluginInstallationPreference or null`

    Organization plugin marketplace: the organization-wide setting every Plugin in it with no setting of its own gets. Null for a member's personal plugin marketplace. One of `required`, `auto_install`, `available`, `not_available`; a value this API does not yet name is returned as stored.

    - `"auto_install"`

    - `"available"`

    - `"not_available"`

    - `"required"`

  - `last_sync_ended_at: string or null`

    RFC 3339. When the most recent synchronization attempt to finish did so, whatever its outcome; for a repository plugin marketplace no synchronization has run on yet, when it was created. Null for a plugin marketplace that is not synchronized from a repository.

    format: date-time

  - `last_sync_read_sha: string or null`

    The commit the last synchronization attempt that reached the repository read, whether or not its content was then accepted (see `sync_status`); an attempt that ends `failed_auth` or `failed_transient` leaves it unchanged. Null until an attempt has first read the repository, and for a plugin marketplace that is not synchronized from a repository.

  - `name: string`

    Fixed for the plugin marketplace's lifetime.

  - `owner: BetaPluginOwner`

    The organization, or the member whose personal plugin marketplace it is.

    - `BetaPluginOwnerOrganization object`

      - `type: "organization"`

        The Plugin lives in a plugin marketplace the organization owns.

        default: organization

    - `BetaPluginOwnerUser object`

      - `type: "user"`

        The Plugin lives in one member's personal plugin marketplace.

        default: user

      - `user_id: string`

        The member's User ID.

  - `source: BetaPluginMarketplaceSource`

    Where the plugin marketplace's Plugins come from: `manual` when they are uploaded; `github`, `gitlab` or `public_git` when they are synchronized from the Git repository the owner connected, into which nothing can be uploaded; `directory` is Anthropic's own catalog, which this API does not list. A value this API does not yet name is returned as stored.

    - `"directory"`

    - `"github"`

    - `"gitlab"`

    - `"manual"`

    - `"public_git"`

  - `sync_status: "failed_auth" or "failed_content" or "failed_limits" or 3 more or null`

    Outcome of the plugin marketplace's most recent synchronization: one of `success`, `in_progress`, `failed_content`, `failed_transient`, `failed_auth`, `failed_limits`; a value this API does not yet name is returned as stored. Null until a synchronization is first attempted — so always for a `manual` plugin marketplace.

    - `"failed_auth"`

    - `"failed_content"`

    - `"failed_limits"`

    - `"failed_transient"`

    - `"in_progress"`

    - `"success"`

### Example

```bash
curl https://api.anthropic.com/v1/organizations/plugin_marketplaces/$MARKETPLACE_ID \
    -H 'anthropic-version: 2026-10-21' \
    -H "Authorization: Bearer $ANTHROPIC_API_KEY"
```

#### Response (200)

```json
{
  "id": "marketplace_01HxQ3v9KpZ2mTn8RwLc4Ys7",
  "created_at": "2026-03-14T09:26:53.589793Z",
  "default_installation_preference": "auto_install",
  "last_sync_ended_at": "2026-03-14T09:26:53.589793Z",
  "last_sync_read_sha": "9fceb02d0ae598e95dc970b74767f19372d61af8",
  "name": "engineering-tools",
  "owner": {
    "type": "organization"
  },
  "source": "directory",
  "sync_status": "success",
  "type": "plugin_marketplace"
}
```

## Update Plugin Marketplace

**POST** `/v1/organizations/plugin_marketplaces/{marketplace_id}`

Set the default installation setting of one of the organization's own plugin
marketplaces. Every Plugin in it without a setting of its own gets this default as
its organization-wide setting, including Plugins added later.

Pass it as `default_installation_preference`. A member's personal marketplace
cannot be updated here (403).

**Accepted credentials:** an Admin API key with the `write:plugins` scope.

**Rate limit:** 60 requests per minute per organization, shared by all Plugins API requests that create, change, or delete something.

The `anthropic-beta: ce-plugins-2026-09-01` header is accepted but not required. A request without it must send `anthropic-version`. The Plugins API is available to Claude Enterprise organizations only. It is not available to Claude Platform (Claude Console) organizations, or to organizations with HIPAA readiness enabled.

### Path parameters

- `marketplace_id: string`

  ID of the plugin marketplace (prefixed `marketplace_`).

### Headers

- `"anthropic-version": optional string`

  The version of the Claude API you want to use.

  Read more about versioning and our version history [here](https://platform.claude.com/docs/en/api/versioning?sdk=http).

- `"anthropic-beta": optional array of AnthropicBeta`

  Optional header to specify the beta version(s) you want to use.

  - `string`

  - `"computer-use-2024-10-22"`

  - `"computer-use-2025-01-24"`

  - `"output-128k-2025-02-19"`

  - `"mcp-client-2025-04-04"`

  - `"mcp-client-2025-11-20"`

  - `"dev-full-thinking-2025-05-14"`

  - `"interleaved-thinking-2025-05-14"`

  - `"code-execution-2025-05-22"`

  - `"context-1m-2025-08-07"`

  - `"context-management-2025-06-27"`

  - `"model-context-window-exceeded-2025-08-26"`

  - `"fast-mode-2026-02-01"`

  - `"output-300k-2026-03-24"`

  - `"user-profiles-2026-03-24"`

  - `"user-profiles-2026-08-18"`

  - `"user-profiles-2026-09-04"`

  - `"advisor-tool-2026-03-01"`

  - `"managed-agents-2026-04-01"`

  - `"dreaming-2026-04-21"`

  - `"thinking-token-count-2026-05-13"`

  - `"server-side-fallback-2026-06-01"`

  - `"server-side-fallback-2026-07-01"`

  - `"fallback-credit-2026-06-01"`

  - `"fallback-credit-2026-07-01"`

  - `"agent-memory-2026-07-22"`

  - `"mid-conversation-tool-changes-2026-07-01"`

  - `"compact-2026-01-12"`

  - `"computer-use-2025-11-24"`

  - `"mcp-tunnels-2026-06-22"`

  - `"structured-outputs-2025-11-13"`

  - `"task-budgets-2026-03-13"`

  - `"thinking-display-updates-2026-08-18"`

  - `"mid-conversation-output-config-2026-07-01"`

  - `"thinking-binding-controls-2026-08-01"`

  - `"mid-conversation-system-clear-at-2026-08-21"`

  - `"compact-2026-09-04"`

  - `"inline-tools-2026-09-15"`

  - `"mcp-client-2026-09-15"`

  - `"ce-plugins-2026-09-01"`

  - `"spend-limit-reads-2026-09-26"`

  - `"telemetry-destinations-2026-08-11"`

  - `"webhooks-2026-10-07"`

  - `"admin-user-sign-out-2026-10-08"`

  - `"message-threads-2026-08-12"`

  - `"analytics-usage-cost-2026-08-24"`

  - `"experimental-claude-tag-2026-10-21"`

  - `"admin-ip-allowlist-2026-10-22"`

  - `"ce-claude-code-managed-settings-2026-10-06"`

  - `"ce-connectors-2026-09-16"`

  - `"ce-project-tags-2026-10-09"`

  - `"efs-2026-10-01"`

  - `"google-managed-data-controls-2026-09-01"`

  - `"mcp-client-2026-11-21"`

  - `"platform-efs-attestation-2026-11-05"`

  - `"resumption-2026-10-08"`

  - `"thinking-display-titles-2026-12-01"`

  - `"user-profiles-billing-2026-10-01"`

### Body parameters

- `default_installation_preference: BetaPluginInstallationPreference`

  The organization-wide installation setting every Plugin in the marketplace without one of its own gets: one of `required`, `auto_install`, `available`, `not_available`. Once set it can be changed but not removed.

  - `"auto_install"`

  - `"available"`

  - `"not_available"`

  - `"required"`

### Returns

- `BetaPluginMarketplace object`

  - `type: "plugin_marketplace"`

    Always `plugin_marketplace`.

    default: plugin_marketplace

  - `id: string`

    The plugin marketplace's ID, prefixed `marketplace_`.

  - `created_at: string`

    RFC 3339.

    format: date-time

  - `default_installation_preference: BetaPluginInstallationPreference or null`

    Organization plugin marketplace: the organization-wide setting every Plugin in it with no setting of its own gets. Null for a member's personal plugin marketplace. One of `required`, `auto_install`, `available`, `not_available`; a value this API does not yet name is returned as stored.

    - `"auto_install"`

    - `"available"`

    - `"not_available"`

    - `"required"`

  - `last_sync_ended_at: string or null`

    RFC 3339. When the most recent synchronization attempt to finish did so, whatever its outcome; for a repository plugin marketplace no synchronization has run on yet, when it was created. Null for a plugin marketplace that is not synchronized from a repository.

    format: date-time

  - `last_sync_read_sha: string or null`

    The commit the last synchronization attempt that reached the repository read, whether or not its content was then accepted (see `sync_status`); an attempt that ends `failed_auth` or `failed_transient` leaves it unchanged. Null until an attempt has first read the repository, and for a plugin marketplace that is not synchronized from a repository.

  - `name: string`

    Fixed for the plugin marketplace's lifetime.

  - `owner: BetaPluginOwner`

    The organization, or the member whose personal plugin marketplace it is.

    - `BetaPluginOwnerOrganization object`

      - `type: "organization"`

        The Plugin lives in a plugin marketplace the organization owns.

        default: organization

    - `BetaPluginOwnerUser object`

      - `type: "user"`

        The Plugin lives in one member's personal plugin marketplace.

        default: user

      - `user_id: string`

        The member's User ID.

  - `source: BetaPluginMarketplaceSource`

    Where the plugin marketplace's Plugins come from: `manual` when they are uploaded; `github`, `gitlab` or `public_git` when they are synchronized from the Git repository the owner connected, into which nothing can be uploaded; `directory` is Anthropic's own catalog, which this API does not list. A value this API does not yet name is returned as stored.

    - `"directory"`

    - `"github"`

    - `"gitlab"`

    - `"manual"`

    - `"public_git"`

  - `sync_status: "failed_auth" or "failed_content" or "failed_limits" or 3 more or null`

    Outcome of the plugin marketplace's most recent synchronization: one of `success`, `in_progress`, `failed_content`, `failed_transient`, `failed_auth`, `failed_limits`; a value this API does not yet name is returned as stored. Null until a synchronization is first attempted — so always for a `manual` plugin marketplace.

    - `"failed_auth"`

    - `"failed_content"`

    - `"failed_limits"`

    - `"failed_transient"`

    - `"in_progress"`

    - `"success"`

### Errors

Any method can also return the general [HTTP errors](https://platform.claude.com/docs/en/api/errors?sdk=http).

Each code below is the value of `error.details.error_code` in the response body.

- `sandbox_egress_restricted` (HTTP status 403)

  The request came from a Claude sandbox with restricted network access, which is not allowed to make this request. Send it from outside the sandbox, or from a sandbox with unrestricted network access.

### Example

```bash
curl https://api.anthropic.com/v1/organizations/plugin_marketplaces/$MARKETPLACE_ID \
    -H 'Content-Type: application/json' \
    -H 'anthropic-version: 2026-10-21' \
    -H "Authorization: Bearer $ANTHROPIC_API_KEY" \
    -d '{
          "default_installation_preference": "available"
        }'
```

#### Response (200)

```json
{
  "id": "marketplace_01HxQ3v9KpZ2mTn8RwLc4Ys7",
  "created_at": "2026-03-14T09:26:53.589793Z",
  "default_installation_preference": "auto_install",
  "last_sync_ended_at": "2026-03-14T09:26:53.589793Z",
  "last_sync_read_sha": "9fceb02d0ae598e95dc970b74767f19372d61af8",
  "name": "engineering-tools",
  "owner": {
    "type": "organization"
  },
  "source": "directory",
  "sync_status": "success",
  "type": "plugin_marketplace"
}
```

## Validate Plugin Marketplace Repository

**POST** `/v1/organizations/plugin_marketplaces/validate_repository`

Check whether a plugin marketplace held in a public GitHub repository would
synchronize into claude.ai, without connecting or storing it.

To check a `.zip` of the marketplace directory instead, use Validate Plugin Marketplace Archive.

The report says whether `marketplace.json` is well-formed, which plugins a
synchronization would skip and why, and which plugins have warnings. A repository that is missing, private, or has no such branch or commit is reported, not refused: the response is a report with `valid: false`.
Plugin sources outside the marketplace
are fetched anonymously from GitHub, so a private one is reported as not found or as
needing a GitHub sign-in; a source on any other host is not fetched here, and the
report notes that it will be checked when the marketplace actually synchronizes.

Nothing is recorded on the Compliance API activity feed.

For a worked example, see [Validate marketplace content](https://platform.claude.com/docs/en/manage-claude/plugins-api?sdk=http#validate-marketplace-content)
in the Plugins API guide.

**Accepted credentials:** an Admin API key with the `read:plugins` or `write:plugins` scope; `read:org_audit` and `read:compliance_org_data` do not grant it.

**Rate limit:** 10 requests per minute per organization, shared by both validation endpoints. Each request also counts toward the 300 per minute that Plugins API `GET` requests share.

The `anthropic-beta: ce-plugins-2026-09-01` header is accepted but not required. A request without it must send `anthropic-version`. The Plugins API is available to Claude Enterprise organizations only. It is not available to Claude Platform (Claude Console) organizations, or to organizations with HIPAA readiness enabled.

### Headers

- `"anthropic-version": optional string`

  The version of the Claude API you want to use.

  Read more about versioning and our version history [here](https://platform.claude.com/docs/en/api/versioning?sdk=http).

- `"anthropic-beta": optional array of AnthropicBeta`

  Optional header to specify the beta version(s) you want to use.

  - `string`

  - `"computer-use-2024-10-22"`

  - `"computer-use-2025-01-24"`

  - `"output-128k-2025-02-19"`

  - `"mcp-client-2025-04-04"`

  - `"mcp-client-2025-11-20"`

  - `"dev-full-thinking-2025-05-14"`

  - `"interleaved-thinking-2025-05-14"`

  - `"code-execution-2025-05-22"`

  - `"context-1m-2025-08-07"`

  - `"context-management-2025-06-27"`

  - `"model-context-window-exceeded-2025-08-26"`

  - `"fast-mode-2026-02-01"`

  - `"output-300k-2026-03-24"`

  - `"user-profiles-2026-03-24"`

  - `"user-profiles-2026-08-18"`

  - `"user-profiles-2026-09-04"`

  - `"advisor-tool-2026-03-01"`

  - `"managed-agents-2026-04-01"`

  - `"dreaming-2026-04-21"`

  - `"thinking-token-count-2026-05-13"`

  - `"server-side-fallback-2026-06-01"`

  - `"server-side-fallback-2026-07-01"`

  - `"fallback-credit-2026-06-01"`

  - `"fallback-credit-2026-07-01"`

  - `"agent-memory-2026-07-22"`

  - `"mid-conversation-tool-changes-2026-07-01"`

  - `"compact-2026-01-12"`

  - `"computer-use-2025-11-24"`

  - `"mcp-tunnels-2026-06-22"`

  - `"structured-outputs-2025-11-13"`

  - `"task-budgets-2026-03-13"`

  - `"thinking-display-updates-2026-08-18"`

  - `"mid-conversation-output-config-2026-07-01"`

  - `"thinking-binding-controls-2026-08-01"`

  - `"mid-conversation-system-clear-at-2026-08-21"`

  - `"compact-2026-09-04"`

  - `"inline-tools-2026-09-15"`

  - `"mcp-client-2026-09-15"`

  - `"ce-plugins-2026-09-01"`

  - `"spend-limit-reads-2026-09-26"`

  - `"telemetry-destinations-2026-08-11"`

  - `"webhooks-2026-10-07"`

  - `"admin-user-sign-out-2026-10-08"`

  - `"message-threads-2026-08-12"`

  - `"analytics-usage-cost-2026-08-24"`

  - `"experimental-claude-tag-2026-10-21"`

  - `"admin-ip-allowlist-2026-10-22"`

  - `"ce-claude-code-managed-settings-2026-10-06"`

  - `"ce-connectors-2026-09-16"`

  - `"ce-project-tags-2026-10-09"`

  - `"efs-2026-10-01"`

  - `"google-managed-data-controls-2026-09-01"`

  - `"mcp-client-2026-11-21"`

  - `"platform-efs-attestation-2026-11-05"`

  - `"resumption-2026-10-08"`

  - `"thinking-display-titles-2026-12-01"`

  - `"user-profiles-billing-2026-10-01"`

### Body parameters

- `repository_url: string`

  The `https://` URL of a public repository on github.com that holds the marketplace. A URL longer than 2,048 characters, on any other host or scheme, with a port other than 443 or 80, with credentials in it, or that does not name exactly `owner/repo` (a trailing `.git` or `/` is accepted) is a 400. A private or missing repository is reported in the response, not refused.

  minLength: 1

- `ref: optional string or null`

  The branch to validate the tip of, or the full 40-character SHA of the commit to validate. When omitted, the branch a synchronization would read (usually the repository's default branch); if that is not the default branch, the report's `ref` says which branch was read. An empty string, a value longer than 255 characters, or one that contains `..` or a character other than ASCII letters, digits, `.`, `_`, `-`, `+`, and `/`, is a 400. Any other value that is not a 40-character SHA is read as a branch name; if the repository has no such branch, the response is a report with `valid: false`, not a 400.

  minLength: 1

### Returns

- `BetaPluginMarketplaceValidationReport object`

  The outcome of validating plugin marketplace content: a report, not a
  stored object, so nothing in it can be retrieved afterwards.

  - `type: "plugin_marketplace_validation_report"`

    Always `plugin_marketplace_validation_report`.

    default: plugin_marketplace_validation_report

  - `commit_sha: string or null`

    The full SHA of the commit that was validated: for a repository, the commit that was read; for an uploaded archive, the commit recorded in the archive's comment (as a Git host's download writes it; not verified), else null.

  - `manifest_error: string or null`

    Set when nothing could be validated: the repository or archive could not be read, or marketplace.json is missing, malformed or over a limit. Null otherwise.

  - `manifest_error_code: string or null`

    A stable identifier for `manifest_error`; null when that is. For these codes, try the same request again later: `marketplace_host_rate_limited`, `marketplace_host_server_error`, `marketplace_host_timeout`, `marketplace_host_unreachable`, `marketplace_repo_access_denied`, `marketplace_validate_deadline_exceeded`, `marketplace_validate_network_error`. Any other code usually means something to fix, which `manifest_error` describes. More codes may be added. `marketplace_validate_deadline_exceeded` can recur when plugin sources outside the marketplace are too many or too large.

  - `plugin_errors: array of BetaPluginMarketplaceValidationPluginErrorObject`

    One entry per plugin a synchronization would skip entirely, keyed by the plugin's name in marketplace.json.

    - `error: string`

      Why the plugin would be skipped by a synchronization.

    - `error_code: string`

      A stable identifier for the reason — the value to branch on. For these codes, try the same request again later: `marketplace_host_rate_limited`, `marketplace_host_server_error`, `marketplace_host_timeout`, `marketplace_host_unreachable`, `marketplace_repo_access_denied`, `marketplace_sync_transient_fetch_budget_exhausted`. Any other code usually means something to fix, which `error` describes. More codes may be added.

    - `name: string`

      The plugin's name, as its entry in marketplace.json declares it.

  - `plugin_warnings: array of BetaPluginMarketplaceValidationPluginWarnings`

    One entry per plugin that has warnings, keyed by the plugin's name in marketplace.json.

    - `name: string`

      The plugin's name, as its entry in marketplace.json declares it.

    - `warnings: array of BetaPluginMarketplaceValidationPluginWarning`

      The plugin's warnings.

      - `error_code: string`

        A stable identifier for the kind of warning. `message` says what to do, if anything. More codes may be added.

      - `message: string`

        What the warning is about, such as what would be left out and why.

  - `ref: string or null`

    For a repository, the branch that was read by name: the one requested, or else the branch a synchronization of this repository is set to read. Null when no branch is named or set and the repository's default branch was read, for a request by commit SHA, and for an uploaded archive.

  - `total_plugin_count: number`

    How many plugins marketplace.json declares; 0 when it could not be read.

  - `valid: boolean`

    True when marketplace.json is well-formed and no plugin would be skipped; warnings never make it false.

### Errors

Any method can also return the general [HTTP errors](https://platform.claude.com/docs/en/api/errors?sdk=http).

Each code below is the value of `error.details.error_code` in the response body.

- `sandbox_egress_restricted` (HTTP status 403)

  The request came from a Claude sandbox with restricted network access, which is not allowed to make this request. Send it from outside the sandbox, or from a sandbox with unrestricted network access.

### Example

```bash
curl https://api.anthropic.com/v1/organizations/plugin_marketplaces/validate_repository \
    -H 'Content-Type: application/json' \
    -H 'anthropic-version: 2026-10-21' \
    -H "Authorization: Bearer $ANTHROPIC_API_KEY" \
    -d '{
          "repository_url": "https://github.com/example-org/example-marketplace",
          "ref": "main"
        }'
```

#### Response (200)

```json
{
  "commit_sha": "9fceb02d0ae598e95dc970b74767f19372d61af8",
  "manifest_error": "manifest_error",
  "manifest_error_code": "marketplace_sync_manifest_not_found",
  "plugin_errors": [
    {
      "error": "error",
      "error_code": "marketplace_sync_plugin_missing_manifest",
      "name": "name"
    }
  ],
  "plugin_warnings": [
    {
      "name": "name",
      "warnings": [
        {
          "error_code": "marketplace_sync_zipball_symlink_dangling",
          "message": "message"
        }
      ]
    }
  ],
  "ref": "main",
  "total_plugin_count": 0,
  "type": "plugin_marketplace_validation_report",
  "valid": false
}
```

## Validate Plugin Marketplace Archive

**POST** `/v1/organizations/plugin_marketplaces/validate_archive`

Check whether a plugin marketplace, uploaded as a `.zip` of the marketplace
directory, would synchronize into claude.ai, without connecting or storing it.

To check a public GitHub repository instead, use Validate Plugin Marketplace Repository.

The report says whether `marketplace.json` is well-formed, which plugins a
synchronization would skip and why, and which plugins have warnings. An archive that cannot be read as a marketplace is reported, not refused: the response is a report with `valid: false`.
Plugin sources outside the marketplace
are fetched anonymously from GitHub, so a private one is reported as not found or as
needing a GitHub sign-in; a source on any other host is not fetched here, and the
report notes that it will be checked when the marketplace actually synchronizes.

Nothing is recorded on the Compliance API activity feed.

For a worked example, see [Validate marketplace content](https://platform.claude.com/docs/en/manage-claude/plugins-api?sdk=http#validate-marketplace-content)
in the Plugins API guide.

**Accepted credentials:** an Admin API key with the `read:plugins` or `write:plugins` scope; `read:org_audit` and `read:compliance_org_data` do not grant it.

**Rate limit:** 10 requests per minute per organization, shared by both validation endpoints. Each request also counts toward the 300 per minute that Plugins API `GET` requests share.

The `anthropic-beta: ce-plugins-2026-09-01` header is accepted but not required. A request without it must send `anthropic-version`. The Plugins API is available to Claude Enterprise organizations only. It is not available to Claude Platform (Claude Console) organizations, or to organizations with HIPAA readiness enabled.

### Headers

- `"anthropic-version": optional string`

  The version of the Claude API you want to use.

  Read more about versioning and our version history [here](https://platform.claude.com/docs/en/api/versioning?sdk=http).

- `"anthropic-beta": optional array of AnthropicBeta`

  Optional header to specify the beta version(s) you want to use.

  - `string`

  - `"computer-use-2024-10-22"`

  - `"computer-use-2025-01-24"`

  - `"output-128k-2025-02-19"`

  - `"mcp-client-2025-04-04"`

  - `"mcp-client-2025-11-20"`

  - `"dev-full-thinking-2025-05-14"`

  - `"interleaved-thinking-2025-05-14"`

  - `"code-execution-2025-05-22"`

  - `"context-1m-2025-08-07"`

  - `"context-management-2025-06-27"`

  - `"model-context-window-exceeded-2025-08-26"`

  - `"fast-mode-2026-02-01"`

  - `"output-300k-2026-03-24"`

  - `"user-profiles-2026-03-24"`

  - `"user-profiles-2026-08-18"`

  - `"user-profiles-2026-09-04"`

  - `"advisor-tool-2026-03-01"`

  - `"managed-agents-2026-04-01"`

  - `"dreaming-2026-04-21"`

  - `"thinking-token-count-2026-05-13"`

  - `"server-side-fallback-2026-06-01"`

  - `"server-side-fallback-2026-07-01"`

  - `"fallback-credit-2026-06-01"`

  - `"fallback-credit-2026-07-01"`

  - `"agent-memory-2026-07-22"`

  - `"mid-conversation-tool-changes-2026-07-01"`

  - `"compact-2026-01-12"`

  - `"computer-use-2025-11-24"`

  - `"mcp-tunnels-2026-06-22"`

  - `"structured-outputs-2025-11-13"`

  - `"task-budgets-2026-03-13"`

  - `"thinking-display-updates-2026-08-18"`

  - `"mid-conversation-output-config-2026-07-01"`

  - `"thinking-binding-controls-2026-08-01"`

  - `"mid-conversation-system-clear-at-2026-08-21"`

  - `"compact-2026-09-04"`

  - `"inline-tools-2026-09-15"`

  - `"mcp-client-2026-09-15"`

  - `"ce-plugins-2026-09-01"`

  - `"spend-limit-reads-2026-09-26"`

  - `"telemetry-destinations-2026-08-11"`

  - `"webhooks-2026-10-07"`

  - `"admin-user-sign-out-2026-10-08"`

  - `"message-threads-2026-08-12"`

  - `"analytics-usage-cost-2026-08-24"`

  - `"experimental-claude-tag-2026-10-21"`

  - `"admin-ip-allowlist-2026-10-22"`

  - `"ce-claude-code-managed-settings-2026-10-06"`

  - `"ce-connectors-2026-09-16"`

  - `"ce-project-tags-2026-10-09"`

  - `"efs-2026-10-01"`

  - `"google-managed-data-controls-2026-09-01"`

  - `"mcp-client-2026-11-21"`

  - `"platform-efs-attestation-2026-11-05"`

  - `"resumption-2026-10-08"`

  - `"thinking-display-titles-2026-12-01"`

  - `"user-profiles-billing-2026-10-01"`

### Body parameters (form-data)

- `archive: file`

  A .zip of the marketplace directory (its contents at the root, or wrapped in one folder as a Git host's download produces), sent as a file part with a filename; DEFLATE- or STORE-compressed, at most 32 MB. A part sent without a filename, a second archive part, or any other form field is a 400; a larger archive is a 413.

  format: binary

### Returns

- `BetaPluginMarketplaceValidationReport object`

  The outcome of validating plugin marketplace content: a report, not a
  stored object, so nothing in it can be retrieved afterwards.

  - `type: "plugin_marketplace_validation_report"`

    Always `plugin_marketplace_validation_report`.

    default: plugin_marketplace_validation_report

  - `commit_sha: string or null`

    The full SHA of the commit that was validated: for a repository, the commit that was read; for an uploaded archive, the commit recorded in the archive's comment (as a Git host's download writes it; not verified), else null.

  - `manifest_error: string or null`

    Set when nothing could be validated: the repository or archive could not be read, or marketplace.json is missing, malformed or over a limit. Null otherwise.

  - `manifest_error_code: string or null`

    A stable identifier for `manifest_error`; null when that is. For these codes, try the same request again later: `marketplace_host_rate_limited`, `marketplace_host_server_error`, `marketplace_host_timeout`, `marketplace_host_unreachable`, `marketplace_repo_access_denied`, `marketplace_validate_deadline_exceeded`, `marketplace_validate_network_error`. Any other code usually means something to fix, which `manifest_error` describes. More codes may be added. `marketplace_validate_deadline_exceeded` can recur when plugin sources outside the marketplace are too many or too large.

  - `plugin_errors: array of BetaPluginMarketplaceValidationPluginErrorObject`

    One entry per plugin a synchronization would skip entirely, keyed by the plugin's name in marketplace.json.

    - `error: string`

      Why the plugin would be skipped by a synchronization.

    - `error_code: string`

      A stable identifier for the reason — the value to branch on. For these codes, try the same request again later: `marketplace_host_rate_limited`, `marketplace_host_server_error`, `marketplace_host_timeout`, `marketplace_host_unreachable`, `marketplace_repo_access_denied`, `marketplace_sync_transient_fetch_budget_exhausted`. Any other code usually means something to fix, which `error` describes. More codes may be added.

    - `name: string`

      The plugin's name, as its entry in marketplace.json declares it.

  - `plugin_warnings: array of BetaPluginMarketplaceValidationPluginWarnings`

    One entry per plugin that has warnings, keyed by the plugin's name in marketplace.json.

    - `name: string`

      The plugin's name, as its entry in marketplace.json declares it.

    - `warnings: array of BetaPluginMarketplaceValidationPluginWarning`

      The plugin's warnings.

      - `error_code: string`

        A stable identifier for the kind of warning. `message` says what to do, if anything. More codes may be added.

      - `message: string`

        What the warning is about, such as what would be left out and why.

  - `ref: string or null`

    For a repository, the branch that was read by name: the one requested, or else the branch a synchronization of this repository is set to read. Null when no branch is named or set and the repository's default branch was read, for a request by commit SHA, and for an uploaded archive.

  - `total_plugin_count: number`

    How many plugins marketplace.json declares; 0 when it could not be read.

  - `valid: boolean`

    True when marketplace.json is well-formed and no plugin would be skipped; warnings never make it false.

### Errors

Any method can also return the general [HTTP errors](https://platform.claude.com/docs/en/api/errors?sdk=http).

Each code below is the value of `error.details.error_code` in the response body.

- `unsupported_charset` (HTTP status 400)

  The request's `Content-Type` header names a charset other than UTF-8, ISO-8859-1 or US-ASCII. Send the request with no charset, or with one of these.

- `sandbox_egress_restricted` (HTTP status 403)

  The request came from a Claude sandbox with restricted network access, which is not allowed to make this request. Send it from outside the sandbox, or from a sandbox with unrestricted network access.

### Example

```bash
curl https://api.anthropic.com/v1/organizations/plugin_marketplaces/validate_archive \
    -H 'Content-Type: multipart/form-data' \
    -H 'anthropic-version: 2026-10-21' \
    -H "Authorization: Bearer $ANTHROPIC_API_KEY" \
    -F 'archive=@/path/to/archive'
```

#### Response (200)

```json
{
  "commit_sha": "9fceb02d0ae598e95dc970b74767f19372d61af8",
  "manifest_error": "manifest_error",
  "manifest_error_code": "marketplace_sync_manifest_not_found",
  "plugin_errors": [
    {
      "error": "error",
      "error_code": "marketplace_sync_plugin_missing_manifest",
      "name": "name"
    }
  ],
  "plugin_warnings": [
    {
      "name": "name",
      "warnings": [
        {
          "error_code": "marketplace_sync_zipball_symlink_dangling",
          "message": "message"
        }
      ]
    }
  ],
  "ref": "main",
  "total_plugin_count": 0,
  "type": "plugin_marketplace_validation_report",
  "valid": false
}
```

## Domain types

### Beta Plugin Marketplace

- `BetaPluginMarketplace object`

  - `type: "plugin_marketplace"`

    Always `plugin_marketplace`.

    default: plugin_marketplace

  - `id: string`

    The plugin marketplace's ID, prefixed `marketplace_`.

  - `created_at: string`

    RFC 3339.

    format: date-time

  - `default_installation_preference: BetaPluginInstallationPreference or null`

    Organization plugin marketplace: the organization-wide setting every Plugin in it with no setting of its own gets. Null for a member's personal plugin marketplace. One of `required`, `auto_install`, `available`, `not_available`; a value this API does not yet name is returned as stored.

    - `"auto_install"`

    - `"available"`

    - `"not_available"`

    - `"required"`

  - `last_sync_ended_at: string or null`

    RFC 3339. When the most recent synchronization attempt to finish did so, whatever its outcome; for a repository plugin marketplace no synchronization has run on yet, when it was created. Null for a plugin marketplace that is not synchronized from a repository.

    format: date-time

  - `last_sync_read_sha: string or null`

    The commit the last synchronization attempt that reached the repository read, whether or not its content was then accepted (see `sync_status`); an attempt that ends `failed_auth` or `failed_transient` leaves it unchanged. Null until an attempt has first read the repository, and for a plugin marketplace that is not synchronized from a repository.

  - `name: string`

    Fixed for the plugin marketplace's lifetime.

  - `owner: BetaPluginOwner`

    The organization, or the member whose personal plugin marketplace it is.

    - `BetaPluginOwnerOrganization object`

      - `type: "organization"`

        The Plugin lives in a plugin marketplace the organization owns.

        default: organization

    - `BetaPluginOwnerUser object`

      - `type: "user"`

        The Plugin lives in one member's personal plugin marketplace.

        default: user

      - `user_id: string`

        The member's User ID.

  - `source: BetaPluginMarketplaceSource`

    Where the plugin marketplace's Plugins come from: `manual` when they are uploaded; `github`, `gitlab` or `public_git` when they are synchronized from the Git repository the owner connected, into which nothing can be uploaded; `directory` is Anthropic's own catalog, which this API does not list. A value this API does not yet name is returned as stored.

    - `"directory"`

    - `"github"`

    - `"gitlab"`

    - `"manual"`

    - `"public_git"`

  - `sync_status: "failed_auth" or "failed_content" or "failed_limits" or 3 more or null`

    Outcome of the plugin marketplace's most recent synchronization: one of `success`, `in_progress`, `failed_content`, `failed_transient`, `failed_auth`, `failed_limits`; a value this API does not yet name is returned as stored. Null until a synchronization is first attempted — so always for a `manual` plugin marketplace.

    - `"failed_auth"`

    - `"failed_content"`

    - `"failed_limits"`

    - `"failed_transient"`

    - `"in_progress"`

    - `"success"`

### Beta Plugin Marketplace Source

- `BetaPluginMarketplaceSource = "directory" or "github" or "gitlab" or 2 more`

  - `"directory"`

  - `"github"`

  - `"gitlab"`

  - `"manual"`

  - `"public_git"`

### Beta Plugin Marketplace Validation Plugin Error Object

- `BetaPluginMarketplaceValidationPluginErrorObject object`

  - `error: string`

    Why the plugin would be skipped by a synchronization.

  - `error_code: string`

    A stable identifier for the reason — the value to branch on. For these codes, try the same request again later: `marketplace_host_rate_limited`, `marketplace_host_server_error`, `marketplace_host_timeout`, `marketplace_host_unreachable`, `marketplace_repo_access_denied`, `marketplace_sync_transient_fetch_budget_exhausted`. Any other code usually means something to fix, which `error` describes. More codes may be added.

  - `name: string`

    The plugin's name, as its entry in marketplace.json declares it.

### Beta Plugin Marketplace Validation Plugin Warning

- `BetaPluginMarketplaceValidationPluginWarning object`

  - `error_code: string`

    A stable identifier for the kind of warning. `message` says what to do, if anything. More codes may be added.

  - `message: string`

    What the warning is about, such as what would be left out and why.

### Beta Plugin Marketplace Validation Plugin Warnings

- `BetaPluginMarketplaceValidationPluginWarnings object`

  - `name: string`

    The plugin's name, as its entry in marketplace.json declares it.

  - `warnings: array of BetaPluginMarketplaceValidationPluginWarning`

    The plugin's warnings.

    - `error_code: string`

      A stable identifier for the kind of warning. `message` says what to do, if anything. More codes may be added.

    - `message: string`

      What the warning is about, such as what would be left out and why.

### Beta Plugin Marketplace Validation Report

- `BetaPluginMarketplaceValidationReport object`

  The outcome of validating plugin marketplace content: a report, not a
  stored object, so nothing in it can be retrieved afterwards.

  - `type: "plugin_marketplace_validation_report"`

    Always `plugin_marketplace_validation_report`.

    default: plugin_marketplace_validation_report

  - `commit_sha: string or null`

    The full SHA of the commit that was validated: for a repository, the commit that was read; for an uploaded archive, the commit recorded in the archive's comment (as a Git host's download writes it; not verified), else null.

  - `manifest_error: string or null`

    Set when nothing could be validated: the repository or archive could not be read, or marketplace.json is missing, malformed or over a limit. Null otherwise.

  - `manifest_error_code: string or null`

    A stable identifier for `manifest_error`; null when that is. For these codes, try the same request again later: `marketplace_host_rate_limited`, `marketplace_host_server_error`, `marketplace_host_timeout`, `marketplace_host_unreachable`, `marketplace_repo_access_denied`, `marketplace_validate_deadline_exceeded`, `marketplace_validate_network_error`. Any other code usually means something to fix, which `manifest_error` describes. More codes may be added. `marketplace_validate_deadline_exceeded` can recur when plugin sources outside the marketplace are too many or too large.

  - `plugin_errors: array of BetaPluginMarketplaceValidationPluginErrorObject`

    One entry per plugin a synchronization would skip entirely, keyed by the plugin's name in marketplace.json.

    - `error: string`

      Why the plugin would be skipped by a synchronization.

    - `error_code: string`

      A stable identifier for the reason — the value to branch on. For these codes, try the same request again later: `marketplace_host_rate_limited`, `marketplace_host_server_error`, `marketplace_host_timeout`, `marketplace_host_unreachable`, `marketplace_repo_access_denied`, `marketplace_sync_transient_fetch_budget_exhausted`. Any other code usually means something to fix, which `error` describes. More codes may be added.

    - `name: string`

      The plugin's name, as its entry in marketplace.json declares it.

  - `plugin_warnings: array of BetaPluginMarketplaceValidationPluginWarnings`

    One entry per plugin that has warnings, keyed by the plugin's name in marketplace.json.

    - `name: string`

      The plugin's name, as its entry in marketplace.json declares it.

    - `warnings: array of BetaPluginMarketplaceValidationPluginWarning`

      The plugin's warnings.

      - `error_code: string`

        A stable identifier for the kind of warning. `message` says what to do, if anything. More codes may be added.

      - `message: string`

        What the warning is about, such as what would be left out and why.

  - `ref: string or null`

    For a repository, the branch that was read by name: the one requested, or else the branch a synchronization of this repository is set to read. Null when no branch is named or set and the repository's default branch was read, for a request by commit SHA, and for an uploaded archive.

  - `total_plugin_count: number`

    How many plugins marketplace.json declares; 0 when it could not be read.

  - `valid: boolean`

    True when marketplace.json is well-formed and no plugin would be skipped; warnings never make it false.