---
title: Plugins
url: https://platform.claude.com/docs/en/api/beta/organization/analytics/plugins
---

# Plugins

## Get Plugin Usage

**GET** `/v1/organizations/analytics/plugins`

Get per-plugin install + invocation usage for a given day, with pagination.

Returns plugin usage metrics for the organization across Claude Code,
Cowork, and Chat and Cowork unified (Cowork's features inside claude.ai
chat), sorted by plugin name. The `plugin_name` value `third-party` is an
aggregate bucket, not a plugin: it collects plugin activity, from any
surface, for which the reporting client did not provide a plugin name — so
an organization's own plugins can contribute both to their own named rows
and to this bucket.

The `plugin_name` value `anthropic-skills` is usually not a plugin that
members installed. It collects use of skills that the Claude desktop app
adds to some of the Cowork and Claude Code sessions it runs, such as
Anthropic's built-in skills and skills enabled on a member's account.
Skills used in chat or in cloud sessions almost never add to this row. So
it can fall even when skill use does not, for example when work moves to
chat or cloud sessions after Chat and Cowork unified is turned on.

Skill use recorded without any plugin is in no `/plugins` row.
`third-party` does not collect it, because that row is for plugins whose
name was not provided. Outside those desktop sessions, this can include
skills enabled on a member's account. Use `/skills` to track skill use.

Use `group_by[]` to break usage out per member, per RBAC group, or per
product surface, and `filter[]` to scope results; the parameter
descriptions list the supported dimensions. Requires an API key with the
`read:analytics` scope. `starting_date` / `ending_date` select
range-rollup mode like `/skills`.

### Query parameters

- `date: optional string`

  UTC date in YYYY-MM-DD format. The day to get plugin usage for. Data is typically available with a 1-day lag (varies by query; the error for a too-recent date names the latest available day) and may be revised by a few percent over the following days. No earlier than 2026-01-01.

  format: date

- `ending_date: optional string`

  UTC date in YYYY-MM-DD format. End of the date range (exclusive); only valid with `starting_date`. Data is typically available with a 1-day lag (varies by query; the error for a too-recent date names the latest available day), so this can be at most today — which is also the default when omitted, resolved once when the first page is served and reused for the rest of the pagination sequence. At most 366 days after `starting_date`.

  format: date

- `"filter[]": optional array of string`

  Filters as `dimension:value`, e.g. `filter[]=rbac_group_id:{id}`. Repeat the param for OR within a dimension and across dimensions for AND. Supported dimensions on this endpoint: `plugin_name`, `product`, `rbac_group_id`, `user_id`. Value forms: `plugin_name` matches case-insensitively; `product` is `chat_cowork_unified`, `claude_code`, or `cowork` (the only surfaces with plugin attribution); `rbac_group_id` takes the tagged id (`rbac_group_...`, as emitted in responses and by the spend-limits API) or a bare group UUID, and matches users who held the group at any point during each covered UTC day (time-of-usage attribution); `user_id` takes a tagged user id (`user_...`), as emitted in responses. An unsupported dimension returns 400. At most 100 entries. `chat_cowork_unified` is accepted as a `product` value only where Chat and Cowork unified is available.

  maxItems: 100

- `"group_by[]": optional array of BetaAnalyticsPluginGroupBy`

  Dimensions to break results out by (e.g. `group_by[]=user_id`). Supported on this endpoint: `product`, `rbac_group_id`, `user_id`. On this endpoint `product` takes the values `chat_cowork_unified`, `claude_code`, or `cowork` only (the surfaces with plugin attribution). Grouped rows carry the requested dimension values as additional fields and paginate like ungrouped responses via `next_page`; an unsupported dimension returns 400. `rbac_group_id` attributes a user to every group they held at any point during each covered UTC day, so grouped rows are not an exclusive partition and can sum above org-level totals. At most 100 entries.

  maxItems: 100

  - `"product"`

  - `"rbac_group_id"`

  - `"user_id"`

- `limit: optional number`

  Number of results per page (1-1000, default 100).

  minimum: 1, maximum: 1000

- `order: optional BetaAnalyticsOrder`

  Sort direction: `asc` or `desc`. Defaults to `asc` for the endpoint's sort column and to `desc` when `order_by` names a metric (a top-N ranking). Applies to `order_by`, or to the endpoint's default sort field when `order_by` is omitted.

  - `"asc"`

  - `"desc"`

- `order_by: optional string`

  Sort field. Supported on this endpoint: `plugin_name`, `distinct_user_count`, `install_count`, `invocation_count`. An unsupported value returns 400. The default is `plugin_name`. Sending it, or `order` without `order_by`, returns 400 if the request also has `group_by[]` or a filter on `product`, `rbac_group_id`, or `user_id`.

- `page: optional string`

  Opaque cursor from a previous response's `next_page` field.

- `starting_date: optional string`

  UTC date in YYYY-MM-DD format. Start of a date range (inclusive). Enables rollup mode: one row per entity aggregated over the whole range — addable counters are summed across days, and a distinct count is never summed where summing could double-count (a field's range value is recomputed exactly over the window, approximate with typical error under 2%, null, or — for the creation-event counts, whose per-day values cannot overlap — a per-day sum that is itself exact; each field's own description says which). Use either `date` or `starting_date`, not both. Data is typically available with a 1-day lag (varies by query; the error for a too-recent date names the latest available day) and may be revised by a few percent over the following days. No earlier than 2026-01-01.

  format: date

### Headers

- `"anthropic-version": optional string`

  The version of the Claude API you want to use.

  Read more about versioning and our version history [here](https://platform.claude.com/docs/en/api/versioning?sdk=http).

### Returns

- `data: array of BetaAnalyticsPluginActivity`

  - `claude_code_metrics: BetaAnalyticsPluginClaudeCodeMetrics`

    Claude Code activity metrics for a single plugin on a given day.

    - `distinct_session_plugin_used_count: number or null`

      Number of distinct Claude Code sessions in which the plugin was invoked. Null on aggregated rows where a distinct count cannot be computed.

  - `cowork_metrics: BetaAnalyticsPluginCoworkMetrics`

    Cowork activity metrics for a single plugin on a given day.

    - `distinct_session_plugin_used_count: number or null`

      Number of distinct Cowork sessions in which the plugin was invoked. Null on aggregated rows where a distinct count cannot be computed.

  - `distinct_user_count: number`

    Number of distinct users with recorded install or invocation activity for the plugin on the requested day (install-only users count), or, in date-range mode, over the requested window — recomputed as an exact distinct count over the window, never a sum of per-day values.

  - `install_count: number or null`

    Number of distinct users who installed the plugin on the requested day, or, in date-range mode, over the requested window — recomputed as an exact distinct count over the window, never a sum of per-day values.

  - `invocation_count: number`

    Number of plugin invocations on the requested day

  - `organization_plugin_id: string or null`

    ID of the organization's own plugin that matches this row, or null if there's no match or the ID is unknown. The Plugins API uses the same ID. Usage reported for this ID may include other plugins with the same name. A future API version will move this ID to `plugin_id`.

  - `plugin_id: string or null`

    Same as `qualified_plugin_name`. A future API version will return the plugin's ID here instead.

  - `plugin_name: string`

    Name of the plugin

  - `qualified_plugin_name: string or null`

    Plugin and marketplace name (e.g. `serena@claude-plugins-official`). Null if it isn't known.

  - `chat_cowork_unified_metrics: optional BetaAnalyticsPluginChatCoworkUnifiedMetrics or null`

    Plugin use recorded while members had Chat and Cowork unified (Cowork's features inside claude.ai chat) turned on. A count is null in date-range mode where it cannot be computed. Omitted from the response where Chat and Cowork unified is not available.

    - `distinct_session_plugin_used_count: number or null`

      Same measure as `cowork_metrics.distinct_session_plugin_used_count`, for activity recorded while members had Chat and Cowork unified turned on. Null on aggregated rows where a distinct count cannot be computed.

  - `product: optional string or null`

    Product that produced this row's activity: one of `chat`, `claude_code`, `cowork`, `office_agent`, or `chat_cowork_unified` (Chat and Cowork unified). These are the canonical Cost & Usage product names; an `office_agent` row's per-surface breakdown is in its `office_metrics`. On `/plugins` only `cowork`, `claude_code` and `chat_cowork_unified` occur (the only surfaces with plugin attribution); on `/artifacts` only `chat`, `claude_code`, `cowork` and `chat_cowork_unified` occur (the surfaces that create artifacts); `/apps/chat/projects` does not support the product dimension (a `product` entry in `group_by[]` or `filter[]` there is rejected). Present only when the request grouped by `product`.

  - `rbac_group_id: optional string or null`

    Tagged RBAC group identifier (`rbac_group_...`), matching the spend-limits API spelling. Present only when the request grouped by `rbac_group_id`.

  - `rbac_group_name: optional string or null`

    Resolved RBAC group display name, alongside `rbac_group_id` when name resolution is available. Null if the group has been deleted or its name could not be resolved; `rbac_group_id` remains the stable key.

  - `user_id: optional string or null`

    Tagged user identifier (e.g. `user_...`). Present only when the request grouped by `user_id`.

- `next_page: string or null`

  Opaque cursor for the next page, or null if no more results

### Example

```bash
curl https://api.anthropic.com/v1/organizations/analytics/plugins \
    -H 'anthropic-version: 2026-10-21' \
    -H "Authorization: Bearer $ANTHROPIC_API_KEY"
```

#### Response (200)

```json
{
  "data": [
    {
      "claude_code_metrics": {
        "distinct_session_plugin_used_count": 0
      },
      "cowork_metrics": {
        "distinct_session_plugin_used_count": 0
      },
      "distinct_user_count": 0,
      "install_count": 0,
      "invocation_count": 0,
      "organization_plugin_id": "organization_plugin_id",
      "plugin_id": "plugin_id",
      "plugin_name": "plugin_name",
      "qualified_plugin_name": "qualified_plugin_name",
      "chat_cowork_unified_metrics": {
        "distinct_session_plugin_used_count": 0
      },
      "product": "product",
      "rbac_group_id": "rbac_group_id",
      "rbac_group_name": "rbac_group_name",
      "user_id": "user_id"
    }
  ],
  "next_page": "next_page"
}
```