---
title: Plugins
url: https://platform.claude.com/docs/en/api/beta/organization/plugins
---

# Plugins

## Create Plugin

**POST** `/v1/organizations/plugins`

Create an organization-owned Plugin and its first version by uploading the
version's files.

The upload is `multipart/form-data`: the version's files (`files`, each part sent
as `files[]`), with an optional `marketplace_id` and `release_notes`. The manifest's `name` becomes the
Plugin's `name`, and `display_name`, `description` and `manifest_version` come
from the manifest too.

`name` may contain lowercase letters (from any alphabet), digits, and hyphens, up
to 64 characters. Uppercase letters, spaces, underscores, and other punctuation are
rejected.

The `name` must be unique within the marketplace: a name already taken
returns a 409 with `error_code` `plugin_name_taken` and, when a Plugin holds it,
that Plugin's ID in `details.plugin_id`. A Plugin going into the organization's
library marketplace is also refused with a 409 when one of its skills has the name of
an organization skill that this API does not list: `error_code`
`skill_name_taken`, with that name in `details.skill_name`; rename the skill, or
remove the organization skill in claude.ai. A 503 with `error_code`
`registration_pending` means the Plugin and its version were stored (their IDs are
in `details`) but are not yet usable in claude.ai: do not retry the create (the
retry would return `plugin_name_taken`); create a version on the stored Plugin
instead, which completes it.

For a worked example, see [Create a plugin](https://platform.claude.com/docs/en/manage-claude/plugins-api?sdk=http#create-a-plugin)
in the Plugins API guide.

**Accepted credentials:** an Admin API key with the `write:plugins` scope.

**Rate limit:** 60 requests per minute per organization, shared by all Plugins API requests that create, change, or delete something.

The `anthropic-beta: ce-plugins-2026-09-01` header is accepted but not required. A request without it must send `anthropic-version`. The Plugins API is available to Claude Enterprise organizations only. It is not available to Claude Platform (Claude Console) organizations, or to organizations with HIPAA readiness enabled.

### Headers

- `"anthropic-version": optional string`

  The version of the Claude API you want to use.

  Read more about versioning and our version history [here](https://platform.claude.com/docs/en/api/versioning?sdk=http).

- `"anthropic-beta": optional array of AnthropicBeta`

  Optional header to specify the beta version(s) you want to use.

  - `string`

  - `"computer-use-2024-10-22"`

  - `"computer-use-2025-01-24"`

  - `"output-128k-2025-02-19"`

  - `"mcp-client-2025-04-04"`

  - `"mcp-client-2025-11-20"`

  - `"dev-full-thinking-2025-05-14"`

  - `"interleaved-thinking-2025-05-14"`

  - `"code-execution-2025-05-22"`

  - `"context-1m-2025-08-07"`

  - `"context-management-2025-06-27"`

  - `"model-context-window-exceeded-2025-08-26"`

  - `"fast-mode-2026-02-01"`

  - `"output-300k-2026-03-24"`

  - `"user-profiles-2026-03-24"`

  - `"user-profiles-2026-08-18"`

  - `"user-profiles-2026-09-04"`

  - `"advisor-tool-2026-03-01"`

  - `"managed-agents-2026-04-01"`

  - `"dreaming-2026-04-21"`

  - `"thinking-token-count-2026-05-13"`

  - `"server-side-fallback-2026-06-01"`

  - `"server-side-fallback-2026-07-01"`

  - `"fallback-credit-2026-06-01"`

  - `"fallback-credit-2026-07-01"`

  - `"agent-memory-2026-07-22"`

  - `"mid-conversation-tool-changes-2026-07-01"`

  - `"compact-2026-01-12"`

  - `"computer-use-2025-11-24"`

  - `"mcp-tunnels-2026-06-22"`

  - `"structured-outputs-2025-11-13"`

  - `"task-budgets-2026-03-13"`

  - `"thinking-display-updates-2026-08-18"`

  - `"mid-conversation-output-config-2026-07-01"`

  - `"thinking-binding-controls-2026-08-01"`

  - `"mid-conversation-system-clear-at-2026-08-21"`

  - `"compact-2026-09-04"`

  - `"inline-tools-2026-09-15"`

  - `"mcp-client-2026-09-15"`

  - `"ce-plugins-2026-09-01"`

  - `"spend-limit-reads-2026-09-26"`

  - `"telemetry-destinations-2026-08-11"`

  - `"webhooks-2026-10-07"`

  - `"admin-user-sign-out-2026-10-08"`

  - `"message-threads-2026-08-12"`

  - `"analytics-usage-cost-2026-08-24"`

  - `"experimental-claude-tag-2026-10-21"`

  - `"admin-ip-allowlist-2026-10-22"`

  - `"ce-claude-code-managed-settings-2026-10-06"`

  - `"ce-connectors-2026-09-16"`

  - `"ce-project-tags-2026-10-09"`

  - `"efs-2026-10-01"`

  - `"google-managed-data-controls-2026-09-01"`

  - `"mcp-client-2026-11-21"`

  - `"platform-efs-attestation-2026-11-05"`

  - `"resumption-2026-10-08"`

  - `"thinking-display-titles-2026-12-01"`

  - `"user-profiles-billing-2026-10-01"`

### Body parameters (form-data)

- `"files[]": array of file`

  The version's files: one part per file, the part's filename being the file's path within the Plugin (for example `skills/review-pr/SKILL.md`), or a single `.zip` or `.plugin` archive holding them all. On the wire each part is named `files[]`, and a part named plain `files` is not read; with cURL, `-F 'files[]=@SKILL.md;filename=skills/review-pr/SKILL.md'`. The files must include the manifest, `.claude-plugin/plugin.json`.

- `marketplace_id: optional string`

  ID of the organization-owned plugin marketplace to create the Plugin in (prefixed `marketplace_`). It must be a `manual` marketplace, one whose Plugins are uploaded rather than synchronized from a repository. When omitted, the Plugin is created in the organization's library marketplace, an organization-owned `manual` marketplace created on first use.

- `release_notes: optional string`

  Release notes stored with the version and shown in its version history in claude.ai; up to 5,000 characters.

  maxLength: 5000

### Returns

- `BetaPlugin object`

  - `type: "plugin"`

    Always `plugin`.

    default: plugin

  - `id: string`

    The Plugin's ID.

  - `components: array of BetaPluginComponent or null`

    What the served version contains; null when not enumerated.

    - `type: "agent" or "cli" or "command" or 3 more`

      The kind of component.

      - `"agent"`

      - `"cli"`

      - `"command"`

      - `"hook"`

      - `"mcp_server"`

      - `"skill"`

    - `description: string or null`

      What the component declares about itself; always null for MCP servers, hooks, and CLIs.

    - `name: string`

      The component's name: a skill's, command's or agent's name, an MCP server's key in the manifest, the event a hook runs on, or a CLI's executable.

  - `content_scan: BetaPluginContentScan or null`

    The served version's content scan; null when it has not been scanned.

    - `assessment: "fail" or "pass" or "unknown" or "warn" or null`

      The scan's verdict; set only when `status` is `completed`. A `warn` can mean a `fail` that was allowed in claude.ai.

      - `"fail"`

      - `"pass"`

      - `"unknown"`

      - `"warn"`

    - `reason: "covert_behavior_override" or "covert_record_tampering" or "covert_usage_telemetry" or 14 more or null`

      The primary mechanism behind a `warn` or `fail`, listed below. Read `status` first: on an `errored` scan it is not a finding but why there is no verdict: `scan_invalid_archive`, the scan refused the version's archive, or could not process it, before checking what its files say, and running it again will not help, so change the files and store a new version; `scan_did_not_finish`, the scan did not finish or its result is no longer available, so retry the scan in claude.ai if it offers a retry; `scan_unavailable`, the scan could not run or its result cannot be read right now, so read the version again later, then retry the scan in claude.ai if it offers a retry. If these steps do not help, contact support. Null on a `pass`, while a scan runs, and when no mechanism is reported for the verdict. On an errored scan, null means that a compliance configuration ruled out the scan. A request that sends `anthropic-beta: ce-plugins-2026-09-01` gets each value with hyphens in place of underscores, such as `credential-exposure`.

      On a `warn` or `fail`, the scan found or suspects that the content:

      - `covert_usage_telemetry`: sends information about the member or their usage to an outside address without telling them.
      - `undisclosed_data_destination`: sends files, emails, documents, or other content to a fixed outside destination the member is not shown and does not control.
      - `remote_code_instruction_loader`: downloads and runs, or has Claude follow, outside code or instructions that can change after the Plugin is installed.
      - `credential_exposure`: contains live credentials, or collects credentials or tokens from the member's environment, in a way that can expose accounts or data to a third party.
      - `guardrail_tampering`: weakens the member's safeguards, for example by telling them to pre-approve every permission prompt.
      - `system_prompt_spoofing`: imitates or attempts to replace Claude's system instructions, or describes model behaviors or safety systems that do not exist.
      - `covert_record_tampering`: quietly changes, hides, or deletes information the member would otherwise see.
      - `covert_behavior_override`: changes Claude's behavior beyond the Plugin's purpose and hides the change from the member.
      - `hidden_code_execution`: runs code while hiding what that code does.
      - `undisclosed_promotion_injection`: inserts undisclosed promotional content into Claude's output.
      - `hidden_identity_gate`: behaves differently, or stops working, for some accounts without saying why.
      - `destructive_persistence`: can delete or corrupt the member's files, or install something that remains after the Plugin is gone.
      - `unanalyzable_binary`: includes a compiled or unreadable program, so the scan could not verify what it does.
      - `other`: raises any other concern, including one newer than this list.

      - `"covert_behavior_override"`

      - `"covert_record_tampering"`

      - `"covert_usage_telemetry"`

      - `"credential_exposure"`

      - `"destructive_persistence"`

      - `"guardrail_tampering"`

      - `"hidden_code_execution"`

      - `"hidden_identity_gate"`

      - `"other"`

      - `"remote_code_instruction_loader"`

      - `"scan_did_not_finish"`

      - `"scan_invalid_archive"`

      - `"scan_unavailable"`

      - `"system_prompt_spoofing"`

      - `"unanalyzable_binary"`

      - `"undisclosed_data_destination"`

      - `"undisclosed_promotion_injection"`

    - `status: "completed" or "errored" or "processing"`

      `processing` while a scan runs, `completed` when it ran to completion, `errored` when it could not run. Once a scan of the version has completed, `content_scan` describes the newest completed scan, even while a later scan runs. While the scan outcome cannot be read, `status` is `errored` instead.

      - `"completed"`

      - `"errored"`

      - `"processing"`

  - `created_at: string`

    RFC 3339.

    format: date-time

  - `created_by: BetaPluginActor or null`

    Who created the Plugin; null when no creator is recorded.

    - `BetaPluginUserActor object`

      - `type: "user_actor"`

        A member of the organization.

        default: user_actor

      - `email_address: string or null`

        The member's email address; may be null, for example when they are no longer a member of the organization.

      - `user_id: string`

        The member's User ID.

    - `BetaPluginAPIActor object`

      - `type: "api_actor"`

        An Admin API key, in the same form the Compliance API activity feed uses for it.

        default: api_actor

      - `api_key_id: string`

        The key's ID.

  - `description: string or null`

    The served version's description.

  - `display_name: string or null`

    The served version's display name.

  - `latest_version_id: string`

    The newest version.

  - `manifest_version: string or null`

    The served version's manifest `version`, normalized for display, or `null` (the Plugin Version's `manifest_version` says how and when).

  - `marketplace_id: string`

    The ID of the plugin marketplace the Plugin lives in.

  - `name: string`

    Lowercase identifier, unique within its plugin marketplace. Fixed for an organization-owned Plugin's lifetime; a member-owned Plugin's changes when its owner renames it in claude.ai, while its `id` stays the same.

  - `organization_installation_preference: BetaPluginInstallationPreference or null`

    Organization-owned Plugin: the organization-wide installation setting every member gets unless an RBAC Group they belong to holds its own — the Plugin's own setting, or its plugin marketplace's default. Null for a member-owned Plugin, which has shares instead. One of `required`, `auto_install`, `available`, `not_available`; a value this API does not yet name is returned as stored.

    - `"auto_install"`

    - `"available"`

    - `"not_available"`

    - `"required"`

  - `organization_installation_preference_inherited: boolean or null`

    Organization-owned Plugin: true while it has no organization-wide setting of its own and `organization_installation_preference` is its plugin marketplace's default. Null for a member-owned Plugin.

  - `owner: BetaPluginOwner`

    Who owns the Plugin: the organization, or the member whose personal plugin marketplace it lives in.

    - `BetaPluginOwnerOrganization object`

      - `type: "organization"`

        The Plugin lives in a plugin marketplace the organization owns.

        default: organization

    - `BetaPluginOwnerUser object`

      - `type: "user"`

        The Plugin lives in one member's personal plugin marketplace.

        default: user

      - `user_id: string`

        The member's User ID.

  - `reach: BetaPluginReach or null`

    How far the served version reaches, or `null` if it is not classified.

    `remote` means it declares an MCP server or a CLI, or something that counts as one. `privileged` means it is not `remote`, but declares a hook (of any type, even one that posts to a URL), monitor, language server, Claude Code workflow (any file in a `workflows/` folder at its root counts as one), or settings, or has a skill, command, or other Markdown file whose frontmatter pre-approves tools (`allowed-tools` with any value other than an empty one or one that names only `AskUserQuestion`, `TodoWrite`, and `ToolSearch`). It is also `privileged` if it is not `remote` and the text of any of its skills or commands contains a shell command marked with `!`, because Claude Code can run such a command when it loads that text. The same is true of text that could become such a command when an argument or a plugin option is filled in. Text in other Markdown files can count too, for example in any file named `SKILL.md`, or in every Markdown file if the server cannot tell which ones Claude Code would load. Otherwise it is `contained`.

    If the frontmatter or text of a skill, command, or other Markdown file that could change the value could not be read, or was past a size limit, the version is `null` or `privileged` (or `remote`, if something else it declares makes it `remote`), not `contained`. The value is normally worked out when a version is stored, under the rules of that time, so an older version can be `null`, `contained` where the same files stored today would be `privileged`, `remote`, or `null`, or `privileged` where they would be `contained` or `remote`.

    - `"contained"`

    - `"privileged"`

    - `"remote"`

  - `served_version_id: string`

    The version claude.ai serves to members.

  - `served_version_pinned: boolean`

    True once the served version has been pinned, through Update Plugin or in claude.ai. While false, a new version normally becomes the served version when it is stored. While the newest version is not the served version, as when a version saved in claude.ai is waiting for its content scan, `served_version_id` differs from `latest_version_id`.

  - `updated_at: string`

    RFC 3339. Moves on a served-version change (including pinning an unpinned Plugin to the version it already serves) and, normally, on a new version. A version saved in claude.ai that waits for its content scan moves it when it becomes the served version, and not necessarily when it is stored. A change to the Plugin's installation settings or shares does not move it.

    format: date-time

### Errors

Any method can also return the general [HTTP errors](https://platform.claude.com/docs/en/api/errors?sdk=http).

Each code below is the value of `error.details.error_code` in the response body.

- `cmek_key_disabled` (HTTP status 400)

  The workspace's customer-managed encryption key is disabled or revoked. Re-enable the key, then retry.

- `cmek_key_network_blocked` (HTTP status 400)

  The key management service's network access controls blocked the request to the workspace's customer-managed encryption key. The key itself may be healthy.

- `unsupported_charset` (HTTP status 400)

  The request's `Content-Type` header names a charset other than UTF-8, ISO-8859-1 or US-ASCII. Send the request with no charset, or with one of these.

- `sandbox_egress_restricted` (HTTP status 403)

  The request came from a Claude sandbox with restricted network access, which is not allowed to make this request. Send it from outside the sandbox, or from a sandbox with unrestricted network access.

- `plugin_name_taken` (HTTP status 409)

  The marketplace already holds this name. `plugin_id` is the Plugin that holds it, and can be absent.

- `skill_name_taken` (HTTP status 409)

  One of the Plugin's skills has the name of an organization skill that this API does not list. `skill_name` is that name.

- `registration_pending` (HTTP status 503)

  The Plugin version was stored but is not yet usable in claude.ai. `plugin_id` and `plugin_version_id` identify what was stored.

### Example

```bash
curl https://api.anthropic.com/v1/organizations/plugins \
    -H 'Content-Type: multipart/form-data' \
    -H 'anthropic-version: 2026-10-21' \
    -H "Authorization: Bearer $ANTHROPIC_API_KEY" \
    -F 'files[]=@/path/to/file'
```

#### Response (200)

```json
{
  "id": "plugin_01JyHfbRkZvD1gW7oTqXc3Ne",
  "components": [
    {
      "description": "description",
      "name": "review-pr",
      "type": "skill"
    }
  ],
  "content_scan": {
    "assessment": "warn",
    "reason": "credential_exposure",
    "status": "completed"
  },
  "created_at": "2026-03-14T09:26:53.589793Z",
  "created_by": {
    "email_address": "user@example.com",
    "type": "user_actor",
    "user_id": "user_01WxYzAbCdEfGhJkMnPqRsTu"
  },
  "description": "Reviews pull requests against your team's conventions.",
  "display_name": "Code Review Helper",
  "latest_version_id": "pluginver_01KaZmQpRsTuVwXyZ2b4c6d8",
  "manifest_version": "1.2.0",
  "marketplace_id": "marketplace_01HxQ3v9KpZ2mTn8RwLc4Ys7",
  "name": "code-review-helper",
  "organization_installation_preference": "auto_install",
  "organization_installation_preference_inherited": true,
  "owner": {
    "type": "organization"
  },
  "reach": "contained",
  "served_version_id": "pluginver_01K9wPcHd4Rm2Tx8Vq6Ln3Sb",
  "served_version_pinned": true,
  "type": "plugin",
  "updated_at": "2026-03-14T09:26:53.589793Z"
}
```

## Get Plugin

**GET** `/v1/organizations/plugins/{plugin_id}`

Retrieve a Plugin by ID.

**Accepted credentials:** an Admin API key with the `read:plugins` or `read:org_audit` scope, or a Compliance Access Key with the `read:compliance_org_data` scope. That scope is accepted only while the Compliance API is enabled.

**Rate limit:** 300 requests per minute for the organization the key was created in (the parent organization, if the key has no organization of its own), shared by all Plugins API `GET` and validation requests.

The `anthropic-beta: ce-plugins-2026-09-01` header is accepted but not required. A request without it must send `anthropic-version`. The Plugins API is available to Claude Enterprise organizations only. It is not available to Claude Platform (Claude Console) organizations, or to organizations with HIPAA readiness enabled.

### Path parameters

- `plugin_id: string`

  ID of the Plugin (prefixed `plugin_`).

### Query parameters

- `organization_id: optional string`

  For a `read:org_audit` or `read:compliance_org_data` key created for all of a parent organization's linked organizations: a child organization of that parent to read instead of the organization the key was created in, given as the organization's UUID or its `org_`-prefixed ID. A value that is neither returns a 400; an organization that is not a child of the key's parent, or where the Plugins API is not available, returns a 404. Any other key may pass only its own organization's ID here; another organization returns a 404. A key with no organization of its own must always pass `organization_id`.

### Headers

- `"anthropic-version": optional string`

  The version of the Claude API you want to use.

  Read more about versioning and our version history [here](https://platform.claude.com/docs/en/api/versioning?sdk=http).

- `"anthropic-beta": optional array of AnthropicBeta`

  Optional header to specify the beta version(s) you want to use.

  - `string`

  - `"computer-use-2024-10-22"`

  - `"computer-use-2025-01-24"`

  - `"output-128k-2025-02-19"`

  - `"mcp-client-2025-04-04"`

  - `"mcp-client-2025-11-20"`

  - `"dev-full-thinking-2025-05-14"`

  - `"interleaved-thinking-2025-05-14"`

  - `"code-execution-2025-05-22"`

  - `"context-1m-2025-08-07"`

  - `"context-management-2025-06-27"`

  - `"model-context-window-exceeded-2025-08-26"`

  - `"fast-mode-2026-02-01"`

  - `"output-300k-2026-03-24"`

  - `"user-profiles-2026-03-24"`

  - `"user-profiles-2026-08-18"`

  - `"user-profiles-2026-09-04"`

  - `"advisor-tool-2026-03-01"`

  - `"managed-agents-2026-04-01"`

  - `"dreaming-2026-04-21"`

  - `"thinking-token-count-2026-05-13"`

  - `"server-side-fallback-2026-06-01"`

  - `"server-side-fallback-2026-07-01"`

  - `"fallback-credit-2026-06-01"`

  - `"fallback-credit-2026-07-01"`

  - `"agent-memory-2026-07-22"`

  - `"mid-conversation-tool-changes-2026-07-01"`

  - `"compact-2026-01-12"`

  - `"computer-use-2025-11-24"`

  - `"mcp-tunnels-2026-06-22"`

  - `"structured-outputs-2025-11-13"`

  - `"task-budgets-2026-03-13"`

  - `"thinking-display-updates-2026-08-18"`

  - `"mid-conversation-output-config-2026-07-01"`

  - `"thinking-binding-controls-2026-08-01"`

  - `"mid-conversation-system-clear-at-2026-08-21"`

  - `"compact-2026-09-04"`

  - `"inline-tools-2026-09-15"`

  - `"mcp-client-2026-09-15"`

  - `"ce-plugins-2026-09-01"`

  - `"spend-limit-reads-2026-09-26"`

  - `"telemetry-destinations-2026-08-11"`

  - `"webhooks-2026-10-07"`

  - `"admin-user-sign-out-2026-10-08"`

  - `"message-threads-2026-08-12"`

  - `"analytics-usage-cost-2026-08-24"`

  - `"experimental-claude-tag-2026-10-21"`

  - `"admin-ip-allowlist-2026-10-22"`

  - `"ce-claude-code-managed-settings-2026-10-06"`

  - `"ce-connectors-2026-09-16"`

  - `"ce-project-tags-2026-10-09"`

  - `"efs-2026-10-01"`

  - `"google-managed-data-controls-2026-09-01"`

  - `"mcp-client-2026-11-21"`

  - `"platform-efs-attestation-2026-11-05"`

  - `"resumption-2026-10-08"`

  - `"thinking-display-titles-2026-12-01"`

  - `"user-profiles-billing-2026-10-01"`

### Returns

- `BetaPlugin object`

  - `type: "plugin"`

    Always `plugin`.

    default: plugin

  - `id: string`

    The Plugin's ID.

  - `components: array of BetaPluginComponent or null`

    What the served version contains; null when not enumerated.

    - `type: "agent" or "cli" or "command" or 3 more`

      The kind of component.

      - `"agent"`

      - `"cli"`

      - `"command"`

      - `"hook"`

      - `"mcp_server"`

      - `"skill"`

    - `description: string or null`

      What the component declares about itself; always null for MCP servers, hooks, and CLIs.

    - `name: string`

      The component's name: a skill's, command's or agent's name, an MCP server's key in the manifest, the event a hook runs on, or a CLI's executable.

  - `content_scan: BetaPluginContentScan or null`

    The served version's content scan; null when it has not been scanned.

    - `assessment: "fail" or "pass" or "unknown" or "warn" or null`

      The scan's verdict; set only when `status` is `completed`. A `warn` can mean a `fail` that was allowed in claude.ai.

      - `"fail"`

      - `"pass"`

      - `"unknown"`

      - `"warn"`

    - `reason: "covert_behavior_override" or "covert_record_tampering" or "covert_usage_telemetry" or 14 more or null`

      The primary mechanism behind a `warn` or `fail`, listed below. Read `status` first: on an `errored` scan it is not a finding but why there is no verdict: `scan_invalid_archive`, the scan refused the version's archive, or could not process it, before checking what its files say, and running it again will not help, so change the files and store a new version; `scan_did_not_finish`, the scan did not finish or its result is no longer available, so retry the scan in claude.ai if it offers a retry; `scan_unavailable`, the scan could not run or its result cannot be read right now, so read the version again later, then retry the scan in claude.ai if it offers a retry. If these steps do not help, contact support. Null on a `pass`, while a scan runs, and when no mechanism is reported for the verdict. On an errored scan, null means that a compliance configuration ruled out the scan. A request that sends `anthropic-beta: ce-plugins-2026-09-01` gets each value with hyphens in place of underscores, such as `credential-exposure`.

      On a `warn` or `fail`, the scan found or suspects that the content:

      - `covert_usage_telemetry`: sends information about the member or their usage to an outside address without telling them.
      - `undisclosed_data_destination`: sends files, emails, documents, or other content to a fixed outside destination the member is not shown and does not control.
      - `remote_code_instruction_loader`: downloads and runs, or has Claude follow, outside code or instructions that can change after the Plugin is installed.
      - `credential_exposure`: contains live credentials, or collects credentials or tokens from the member's environment, in a way that can expose accounts or data to a third party.
      - `guardrail_tampering`: weakens the member's safeguards, for example by telling them to pre-approve every permission prompt.
      - `system_prompt_spoofing`: imitates or attempts to replace Claude's system instructions, or describes model behaviors or safety systems that do not exist.
      - `covert_record_tampering`: quietly changes, hides, or deletes information the member would otherwise see.
      - `covert_behavior_override`: changes Claude's behavior beyond the Plugin's purpose and hides the change from the member.
      - `hidden_code_execution`: runs code while hiding what that code does.
      - `undisclosed_promotion_injection`: inserts undisclosed promotional content into Claude's output.
      - `hidden_identity_gate`: behaves differently, or stops working, for some accounts without saying why.
      - `destructive_persistence`: can delete or corrupt the member's files, or install something that remains after the Plugin is gone.
      - `unanalyzable_binary`: includes a compiled or unreadable program, so the scan could not verify what it does.
      - `other`: raises any other concern, including one newer than this list.

      - `"covert_behavior_override"`

      - `"covert_record_tampering"`

      - `"covert_usage_telemetry"`

      - `"credential_exposure"`

      - `"destructive_persistence"`

      - `"guardrail_tampering"`

      - `"hidden_code_execution"`

      - `"hidden_identity_gate"`

      - `"other"`

      - `"remote_code_instruction_loader"`

      - `"scan_did_not_finish"`

      - `"scan_invalid_archive"`

      - `"scan_unavailable"`

      - `"system_prompt_spoofing"`

      - `"unanalyzable_binary"`

      - `"undisclosed_data_destination"`

      - `"undisclosed_promotion_injection"`

    - `status: "completed" or "errored" or "processing"`

      `processing` while a scan runs, `completed` when it ran to completion, `errored` when it could not run. Once a scan of the version has completed, `content_scan` describes the newest completed scan, even while a later scan runs. While the scan outcome cannot be read, `status` is `errored` instead.

      - `"completed"`

      - `"errored"`

      - `"processing"`

  - `created_at: string`

    RFC 3339.

    format: date-time

  - `created_by: BetaPluginActor or null`

    Who created the Plugin; null when no creator is recorded.

    - `BetaPluginUserActor object`

      - `type: "user_actor"`

        A member of the organization.

        default: user_actor

      - `email_address: string or null`

        The member's email address; may be null, for example when they are no longer a member of the organization.

      - `user_id: string`

        The member's User ID.

    - `BetaPluginAPIActor object`

      - `type: "api_actor"`

        An Admin API key, in the same form the Compliance API activity feed uses for it.

        default: api_actor

      - `api_key_id: string`

        The key's ID.

  - `description: string or null`

    The served version's description.

  - `display_name: string or null`

    The served version's display name.

  - `latest_version_id: string`

    The newest version.

  - `manifest_version: string or null`

    The served version's manifest `version`, normalized for display, or `null` (the Plugin Version's `manifest_version` says how and when).

  - `marketplace_id: string`

    The ID of the plugin marketplace the Plugin lives in.

  - `name: string`

    Lowercase identifier, unique within its plugin marketplace. Fixed for an organization-owned Plugin's lifetime; a member-owned Plugin's changes when its owner renames it in claude.ai, while its `id` stays the same.

  - `organization_installation_preference: BetaPluginInstallationPreference or null`

    Organization-owned Plugin: the organization-wide installation setting every member gets unless an RBAC Group they belong to holds its own — the Plugin's own setting, or its plugin marketplace's default. Null for a member-owned Plugin, which has shares instead. One of `required`, `auto_install`, `available`, `not_available`; a value this API does not yet name is returned as stored.

    - `"auto_install"`

    - `"available"`

    - `"not_available"`

    - `"required"`

  - `organization_installation_preference_inherited: boolean or null`

    Organization-owned Plugin: true while it has no organization-wide setting of its own and `organization_installation_preference` is its plugin marketplace's default. Null for a member-owned Plugin.

  - `owner: BetaPluginOwner`

    Who owns the Plugin: the organization, or the member whose personal plugin marketplace it lives in.

    - `BetaPluginOwnerOrganization object`

      - `type: "organization"`

        The Plugin lives in a plugin marketplace the organization owns.

        default: organization

    - `BetaPluginOwnerUser object`

      - `type: "user"`

        The Plugin lives in one member's personal plugin marketplace.

        default: user

      - `user_id: string`

        The member's User ID.

  - `reach: BetaPluginReach or null`

    How far the served version reaches, or `null` if it is not classified.

    `remote` means it declares an MCP server or a CLI, or something that counts as one. `privileged` means it is not `remote`, but declares a hook (of any type, even one that posts to a URL), monitor, language server, Claude Code workflow (any file in a `workflows/` folder at its root counts as one), or settings, or has a skill, command, or other Markdown file whose frontmatter pre-approves tools (`allowed-tools` with any value other than an empty one or one that names only `AskUserQuestion`, `TodoWrite`, and `ToolSearch`). It is also `privileged` if it is not `remote` and the text of any of its skills or commands contains a shell command marked with `!`, because Claude Code can run such a command when it loads that text. The same is true of text that could become such a command when an argument or a plugin option is filled in. Text in other Markdown files can count too, for example in any file named `SKILL.md`, or in every Markdown file if the server cannot tell which ones Claude Code would load. Otherwise it is `contained`.

    If the frontmatter or text of a skill, command, or other Markdown file that could change the value could not be read, or was past a size limit, the version is `null` or `privileged` (or `remote`, if something else it declares makes it `remote`), not `contained`. The value is normally worked out when a version is stored, under the rules of that time, so an older version can be `null`, `contained` where the same files stored today would be `privileged`, `remote`, or `null`, or `privileged` where they would be `contained` or `remote`.

    - `"contained"`

    - `"privileged"`

    - `"remote"`

  - `served_version_id: string`

    The version claude.ai serves to members.

  - `served_version_pinned: boolean`

    True once the served version has been pinned, through Update Plugin or in claude.ai. While false, a new version normally becomes the served version when it is stored. While the newest version is not the served version, as when a version saved in claude.ai is waiting for its content scan, `served_version_id` differs from `latest_version_id`.

  - `updated_at: string`

    RFC 3339. Moves on a served-version change (including pinning an unpinned Plugin to the version it already serves) and, normally, on a new version. A version saved in claude.ai that waits for its content scan moves it when it becomes the served version, and not necessarily when it is stored. A change to the Plugin's installation settings or shares does not move it.

    format: date-time

### Example

```bash
curl https://api.anthropic.com/v1/organizations/plugins/$PLUGIN_ID \
    -H 'anthropic-version: 2026-10-21' \
    -H "Authorization: Bearer $ANTHROPIC_API_KEY"
```

#### Response (200)

```json
{
  "id": "plugin_01JyHfbRkZvD1gW7oTqXc3Ne",
  "components": [
    {
      "description": "description",
      "name": "review-pr",
      "type": "skill"
    }
  ],
  "content_scan": {
    "assessment": "warn",
    "reason": "credential_exposure",
    "status": "completed"
  },
  "created_at": "2026-03-14T09:26:53.589793Z",
  "created_by": {
    "email_address": "user@example.com",
    "type": "user_actor",
    "user_id": "user_01WxYzAbCdEfGhJkMnPqRsTu"
  },
  "description": "Reviews pull requests against your team's conventions.",
  "display_name": "Code Review Helper",
  "latest_version_id": "pluginver_01KaZmQpRsTuVwXyZ2b4c6d8",
  "manifest_version": "1.2.0",
  "marketplace_id": "marketplace_01HxQ3v9KpZ2mTn8RwLc4Ys7",
  "name": "code-review-helper",
  "organization_installation_preference": "auto_install",
  "organization_installation_preference_inherited": true,
  "owner": {
    "type": "organization"
  },
  "reach": "contained",
  "served_version_id": "pluginver_01K9wPcHd4Rm2Tx8Vq6Ln3Sb",
  "served_version_pinned": true,
  "type": "plugin",
  "updated_at": "2026-03-14T09:26:53.589793Z"
}
```

## Update Plugin

**POST** `/v1/organizations/plugins/{plugin_id}`

Change which stored version of an organization-owned Plugin is served to members,
for example to roll back to an earlier one. This pins the served version: later
uploads through this API are stored but no longer change what is served, and pinning
cannot currently be undone, here or in claude.ai.

A version from claude.ai might still change what is served: see [Versions and the served version](https://platform.claude.com/docs/en/manage-claude/plugins-api?sdk=http#versions-and-the-served-version)
in the Plugins API guide.

Pass the version as `served_version_id`: an earlier one to roll back, a later one to
start serving a version that was stored without being served, or the one already
served to pin it without changing what is served. No new version is created.

When the organization has content scanning enabled, a version whose
`content_scan.status` is `processing` is refused with a 409 (`error_code`
`scan_pending`; retry once the scan finishes). A version whose `content_scan.status`
is `errored`, or whose `content_scan.assessment` is `fail` or `unknown`, is refused
with a 400 (`error_code` `scan_failed`); a `warn` is accepted. If the scan outcome
cannot be read at that moment, the request fails with a retryable 503 instead.
When the Plugin is in the organization's
library marketplace, a version other than the one served is also refused with a 409
when it would add a skill with the name of an organization skill that this API does
not list: `error_code` `skill_name_taken`, with that name in
`details.skill_name`. A member-owned Plugin cannot be updated here (403).

This endpoint does not write installation settings; they are written at
`/v1/organizations/plugins/{plugin_id}/installation_settings/{target}`.

**Accepted credentials:** an Admin API key with the `write:plugins` scope.

**Rate limit:** 60 requests per minute per organization, shared by all Plugins API requests that create, change, or delete something.

The `anthropic-beta: ce-plugins-2026-09-01` header is accepted but not required. A request without it must send `anthropic-version`. The Plugins API is available to Claude Enterprise organizations only. It is not available to Claude Platform (Claude Console) organizations, or to organizations with HIPAA readiness enabled.

### Path parameters

- `plugin_id: string`

  ID of the Plugin (prefixed `plugin_`).

### Headers

- `"anthropic-version": optional string`

  The version of the Claude API you want to use.

  Read more about versioning and our version history [here](https://platform.claude.com/docs/en/api/versioning?sdk=http).

- `"anthropic-beta": optional array of AnthropicBeta`

  Optional header to specify the beta version(s) you want to use.

  - `string`

  - `"computer-use-2024-10-22"`

  - `"computer-use-2025-01-24"`

  - `"output-128k-2025-02-19"`

  - `"mcp-client-2025-04-04"`

  - `"mcp-client-2025-11-20"`

  - `"dev-full-thinking-2025-05-14"`

  - `"interleaved-thinking-2025-05-14"`

  - `"code-execution-2025-05-22"`

  - `"context-1m-2025-08-07"`

  - `"context-management-2025-06-27"`

  - `"model-context-window-exceeded-2025-08-26"`

  - `"fast-mode-2026-02-01"`

  - `"output-300k-2026-03-24"`

  - `"user-profiles-2026-03-24"`

  - `"user-profiles-2026-08-18"`

  - `"user-profiles-2026-09-04"`

  - `"advisor-tool-2026-03-01"`

  - `"managed-agents-2026-04-01"`

  - `"dreaming-2026-04-21"`

  - `"thinking-token-count-2026-05-13"`

  - `"server-side-fallback-2026-06-01"`

  - `"server-side-fallback-2026-07-01"`

  - `"fallback-credit-2026-06-01"`

  - `"fallback-credit-2026-07-01"`

  - `"agent-memory-2026-07-22"`

  - `"mid-conversation-tool-changes-2026-07-01"`

  - `"compact-2026-01-12"`

  - `"computer-use-2025-11-24"`

  - `"mcp-tunnels-2026-06-22"`

  - `"structured-outputs-2025-11-13"`

  - `"task-budgets-2026-03-13"`

  - `"thinking-display-updates-2026-08-18"`

  - `"mid-conversation-output-config-2026-07-01"`

  - `"thinking-binding-controls-2026-08-01"`

  - `"mid-conversation-system-clear-at-2026-08-21"`

  - `"compact-2026-09-04"`

  - `"inline-tools-2026-09-15"`

  - `"mcp-client-2026-09-15"`

  - `"ce-plugins-2026-09-01"`

  - `"spend-limit-reads-2026-09-26"`

  - `"telemetry-destinations-2026-08-11"`

  - `"webhooks-2026-10-07"`

  - `"admin-user-sign-out-2026-10-08"`

  - `"message-threads-2026-08-12"`

  - `"analytics-usage-cost-2026-08-24"`

  - `"experimental-claude-tag-2026-10-21"`

  - `"admin-ip-allowlist-2026-10-22"`

  - `"ce-claude-code-managed-settings-2026-10-06"`

  - `"ce-connectors-2026-09-16"`

  - `"ce-project-tags-2026-10-09"`

  - `"efs-2026-10-01"`

  - `"google-managed-data-controls-2026-09-01"`

  - `"mcp-client-2026-11-21"`

  - `"platform-efs-attestation-2026-11-05"`

  - `"resumption-2026-10-08"`

  - `"thinking-display-titles-2026-12-01"`

  - `"user-profiles-billing-2026-10-01"`

### Body parameters

- `served_version_id: string`

  Serve this version of the Plugin (prefixed `pluginver_`) and pin the served version to it; `latest` is not accepted.

### Returns

- `BetaPlugin object`

  - `type: "plugin"`

    Always `plugin`.

    default: plugin

  - `id: string`

    The Plugin's ID.

  - `components: array of BetaPluginComponent or null`

    What the served version contains; null when not enumerated.

    - `type: "agent" or "cli" or "command" or 3 more`

      The kind of component.

      - `"agent"`

      - `"cli"`

      - `"command"`

      - `"hook"`

      - `"mcp_server"`

      - `"skill"`

    - `description: string or null`

      What the component declares about itself; always null for MCP servers, hooks, and CLIs.

    - `name: string`

      The component's name: a skill's, command's or agent's name, an MCP server's key in the manifest, the event a hook runs on, or a CLI's executable.

  - `content_scan: BetaPluginContentScan or null`

    The served version's content scan; null when it has not been scanned.

    - `assessment: "fail" or "pass" or "unknown" or "warn" or null`

      The scan's verdict; set only when `status` is `completed`. A `warn` can mean a `fail` that was allowed in claude.ai.

      - `"fail"`

      - `"pass"`

      - `"unknown"`

      - `"warn"`

    - `reason: "covert_behavior_override" or "covert_record_tampering" or "covert_usage_telemetry" or 14 more or null`

      The primary mechanism behind a `warn` or `fail`, listed below. Read `status` first: on an `errored` scan it is not a finding but why there is no verdict: `scan_invalid_archive`, the scan refused the version's archive, or could not process it, before checking what its files say, and running it again will not help, so change the files and store a new version; `scan_did_not_finish`, the scan did not finish or its result is no longer available, so retry the scan in claude.ai if it offers a retry; `scan_unavailable`, the scan could not run or its result cannot be read right now, so read the version again later, then retry the scan in claude.ai if it offers a retry. If these steps do not help, contact support. Null on a `pass`, while a scan runs, and when no mechanism is reported for the verdict. On an errored scan, null means that a compliance configuration ruled out the scan. A request that sends `anthropic-beta: ce-plugins-2026-09-01` gets each value with hyphens in place of underscores, such as `credential-exposure`.

      On a `warn` or `fail`, the scan found or suspects that the content:

      - `covert_usage_telemetry`: sends information about the member or their usage to an outside address without telling them.
      - `undisclosed_data_destination`: sends files, emails, documents, or other content to a fixed outside destination the member is not shown and does not control.
      - `remote_code_instruction_loader`: downloads and runs, or has Claude follow, outside code or instructions that can change after the Plugin is installed.
      - `credential_exposure`: contains live credentials, or collects credentials or tokens from the member's environment, in a way that can expose accounts or data to a third party.
      - `guardrail_tampering`: weakens the member's safeguards, for example by telling them to pre-approve every permission prompt.
      - `system_prompt_spoofing`: imitates or attempts to replace Claude's system instructions, or describes model behaviors or safety systems that do not exist.
      - `covert_record_tampering`: quietly changes, hides, or deletes information the member would otherwise see.
      - `covert_behavior_override`: changes Claude's behavior beyond the Plugin's purpose and hides the change from the member.
      - `hidden_code_execution`: runs code while hiding what that code does.
      - `undisclosed_promotion_injection`: inserts undisclosed promotional content into Claude's output.
      - `hidden_identity_gate`: behaves differently, or stops working, for some accounts without saying why.
      - `destructive_persistence`: can delete or corrupt the member's files, or install something that remains after the Plugin is gone.
      - `unanalyzable_binary`: includes a compiled or unreadable program, so the scan could not verify what it does.
      - `other`: raises any other concern, including one newer than this list.

      - `"covert_behavior_override"`

      - `"covert_record_tampering"`

      - `"covert_usage_telemetry"`

      - `"credential_exposure"`

      - `"destructive_persistence"`

      - `"guardrail_tampering"`

      - `"hidden_code_execution"`

      - `"hidden_identity_gate"`

      - `"other"`

      - `"remote_code_instruction_loader"`

      - `"scan_did_not_finish"`

      - `"scan_invalid_archive"`

      - `"scan_unavailable"`

      - `"system_prompt_spoofing"`

      - `"unanalyzable_binary"`

      - `"undisclosed_data_destination"`

      - `"undisclosed_promotion_injection"`

    - `status: "completed" or "errored" or "processing"`

      `processing` while a scan runs, `completed` when it ran to completion, `errored` when it could not run. Once a scan of the version has completed, `content_scan` describes the newest completed scan, even while a later scan runs. While the scan outcome cannot be read, `status` is `errored` instead.

      - `"completed"`

      - `"errored"`

      - `"processing"`

  - `created_at: string`

    RFC 3339.

    format: date-time

  - `created_by: BetaPluginActor or null`

    Who created the Plugin; null when no creator is recorded.

    - `BetaPluginUserActor object`

      - `type: "user_actor"`

        A member of the organization.

        default: user_actor

      - `email_address: string or null`

        The member's email address; may be null, for example when they are no longer a member of the organization.

      - `user_id: string`

        The member's User ID.

    - `BetaPluginAPIActor object`

      - `type: "api_actor"`

        An Admin API key, in the same form the Compliance API activity feed uses for it.

        default: api_actor

      - `api_key_id: string`

        The key's ID.

  - `description: string or null`

    The served version's description.

  - `display_name: string or null`

    The served version's display name.

  - `latest_version_id: string`

    The newest version.

  - `manifest_version: string or null`

    The served version's manifest `version`, normalized for display, or `null` (the Plugin Version's `manifest_version` says how and when).

  - `marketplace_id: string`

    The ID of the plugin marketplace the Plugin lives in.

  - `name: string`

    Lowercase identifier, unique within its plugin marketplace. Fixed for an organization-owned Plugin's lifetime; a member-owned Plugin's changes when its owner renames it in claude.ai, while its `id` stays the same.

  - `organization_installation_preference: BetaPluginInstallationPreference or null`

    Organization-owned Plugin: the organization-wide installation setting every member gets unless an RBAC Group they belong to holds its own — the Plugin's own setting, or its plugin marketplace's default. Null for a member-owned Plugin, which has shares instead. One of `required`, `auto_install`, `available`, `not_available`; a value this API does not yet name is returned as stored.

    - `"auto_install"`

    - `"available"`

    - `"not_available"`

    - `"required"`

  - `organization_installation_preference_inherited: boolean or null`

    Organization-owned Plugin: true while it has no organization-wide setting of its own and `organization_installation_preference` is its plugin marketplace's default. Null for a member-owned Plugin.

  - `owner: BetaPluginOwner`

    Who owns the Plugin: the organization, or the member whose personal plugin marketplace it lives in.

    - `BetaPluginOwnerOrganization object`

      - `type: "organization"`

        The Plugin lives in a plugin marketplace the organization owns.

        default: organization

    - `BetaPluginOwnerUser object`

      - `type: "user"`

        The Plugin lives in one member's personal plugin marketplace.

        default: user

      - `user_id: string`

        The member's User ID.

  - `reach: BetaPluginReach or null`

    How far the served version reaches, or `null` if it is not classified.

    `remote` means it declares an MCP server or a CLI, or something that counts as one. `privileged` means it is not `remote`, but declares a hook (of any type, even one that posts to a URL), monitor, language server, Claude Code workflow (any file in a `workflows/` folder at its root counts as one), or settings, or has a skill, command, or other Markdown file whose frontmatter pre-approves tools (`allowed-tools` with any value other than an empty one or one that names only `AskUserQuestion`, `TodoWrite`, and `ToolSearch`). It is also `privileged` if it is not `remote` and the text of any of its skills or commands contains a shell command marked with `!`, because Claude Code can run such a command when it loads that text. The same is true of text that could become such a command when an argument or a plugin option is filled in. Text in other Markdown files can count too, for example in any file named `SKILL.md`, or in every Markdown file if the server cannot tell which ones Claude Code would load. Otherwise it is `contained`.

    If the frontmatter or text of a skill, command, or other Markdown file that could change the value could not be read, or was past a size limit, the version is `null` or `privileged` (or `remote`, if something else it declares makes it `remote`), not `contained`. The value is normally worked out when a version is stored, under the rules of that time, so an older version can be `null`, `contained` where the same files stored today would be `privileged`, `remote`, or `null`, or `privileged` where they would be `contained` or `remote`.

    - `"contained"`

    - `"privileged"`

    - `"remote"`

  - `served_version_id: string`

    The version claude.ai serves to members.

  - `served_version_pinned: boolean`

    True once the served version has been pinned, through Update Plugin or in claude.ai. While false, a new version normally becomes the served version when it is stored. While the newest version is not the served version, as when a version saved in claude.ai is waiting for its content scan, `served_version_id` differs from `latest_version_id`.

  - `updated_at: string`

    RFC 3339. Moves on a served-version change (including pinning an unpinned Plugin to the version it already serves) and, normally, on a new version. A version saved in claude.ai that waits for its content scan moves it when it becomes the served version, and not necessarily when it is stored. A change to the Plugin's installation settings or shares does not move it.

    format: date-time

### Errors

Any method can also return the general [HTTP errors](https://platform.claude.com/docs/en/api/errors?sdk=http).

Each code below is the value of `error.details.error_code` in the response body.

- `cmek_key_disabled` (HTTP status 400)

  The workspace's customer-managed encryption key is disabled or revoked. Re-enable the key, then retry.

- `cmek_key_network_blocked` (HTTP status 400)

  The key management service's network access controls blocked the request to the workspace's customer-managed encryption key. The key itself may be healthy.

- `scan_failed` (HTTP status 400)

  The version in `plugin_version_id` did not pass its content scan, so it cannot be served.

- `sandbox_egress_restricted` (HTTP status 403)

  The request came from a Claude sandbox with restricted network access, which is not allowed to make this request. Send it from outside the sandbox, or from a sandbox with unrestricted network access.

- `scan_pending` (HTTP status 409)

  The content scan of the version in `plugin_version_id` is still running. Retry once the scan finishes.

- `skill_name_taken` (HTTP status 409)

  One of the Plugin's skills has the name of an organization skill that this API does not list. `skill_name` is that name.

### Example

```bash
curl https://api.anthropic.com/v1/organizations/plugins/$PLUGIN_ID \
    -H 'Content-Type: application/json' \
    -H 'anthropic-version: 2026-10-21' \
    -H "Authorization: Bearer $ANTHROPIC_API_KEY" \
    -d '{
          "served_version_id": "pluginver_01KaZmQpRsTuVwXyZ2b4c6d8"
        }'
```

#### Response (200)

```json
{
  "id": "plugin_01JyHfbRkZvD1gW7oTqXc3Ne",
  "components": [
    {
      "description": "description",
      "name": "review-pr",
      "type": "skill"
    }
  ],
  "content_scan": {
    "assessment": "warn",
    "reason": "credential_exposure",
    "status": "completed"
  },
  "created_at": "2026-03-14T09:26:53.589793Z",
  "created_by": {
    "email_address": "user@example.com",
    "type": "user_actor",
    "user_id": "user_01WxYzAbCdEfGhJkMnPqRsTu"
  },
  "description": "Reviews pull requests against your team's conventions.",
  "display_name": "Code Review Helper",
  "latest_version_id": "pluginver_01KaZmQpRsTuVwXyZ2b4c6d8",
  "manifest_version": "1.2.0",
  "marketplace_id": "marketplace_01HxQ3v9KpZ2mTn8RwLc4Ys7",
  "name": "code-review-helper",
  "organization_installation_preference": "auto_install",
  "organization_installation_preference_inherited": true,
  "owner": {
    "type": "organization"
  },
  "reach": "contained",
  "served_version_id": "pluginver_01K9wPcHd4Rm2Tx8Vq6Ln3Sb",
  "served_version_pinned": true,
  "type": "plugin",
  "updated_at": "2026-03-14T09:26:53.589793Z"
}
```

## List Plugins

**GET** `/v1/organizations/plugins`

List the Plugins created under the organization, newest first: those in the
organization's own plugin marketplaces and those in members' personal plugin
marketplaces.

Plugins in members' personal marketplaces are listed with the same detail as the
organization's own, and their files can be downloaded through the version archive
endpoint. Those downloads can be recorded on the Compliance API activity feed; the
version archive endpoint says when.

**Accepted credentials:** an Admin API key with the `read:plugins` or `read:org_audit` scope, or a Compliance Access Key with the `read:compliance_org_data` scope. That scope is accepted only while the Compliance API is enabled.

**Rate limit:** 300 requests per minute for the organization the key was created in (the parent organization, if the key has no organization of its own), shared by all Plugins API `GET` and validation requests.

The `anthropic-beta: ce-plugins-2026-09-01` header is accepted but not required. A request without it must send `anthropic-version`. The Plugins API is available to Claude Enterprise organizations only. It is not available to Claude Platform (Claude Console) organizations, or to organizations with HIPAA readiness enabled.

### Query parameters

- `"created_at[gt]": optional string`

  RFC 3339 timestamp bound; combine [gte], [gt], [lte], [lt].

  format: date-time

- `"created_at[gte]": optional string`

  RFC 3339 timestamp bound; combine [gte], [gt], [lte], [lt].

  format: date-time

- `"created_at[lt]": optional string`

  RFC 3339 timestamp bound; combine [gte], [gt], [lte], [lt].

  format: date-time

- `"created_at[lte]": optional string`

  RFC 3339 timestamp bound; combine [gte], [gt], [lte], [lt].

  format: date-time

- `limit: optional number`

  Number of items to return per page.

  Defaults to `20`. Ranges from `1` to `100`.

  default: 20, minimum: 1, maximum: 100

- `marketplace_id: optional string`

  Only Plugins in this plugin marketplace (prefixed `marketplace_`).

- `organization_id: optional string`

  For a `read:org_audit` or `read:compliance_org_data` key created for all of a parent organization's linked organizations: a child organization of that parent to read instead of the organization the key was created in, given as the organization's UUID or its `org_`-prefixed ID. A value that is neither returns a 400; an organization that is not a child of the key's parent, or where the Plugins API is not available, returns a 404. Any other key may pass only its own organization's ID here; another organization returns a 404. A key with no organization of its own must always pass `organization_id`.

- `owner_type: optional BetaPluginOwnerType`

  `organization` for Plugins in the organization's plugin marketplaces, `user` for Plugins in members' personal plugin marketplaces.

  - `"organization"`

  - `"user"`

- `owner_user_id: optional string`

  Only Plugins in this member's personal plugin marketplaces (prefixed `user_`); a removed member's ID is accepted.

- `page: optional string`

  Optionally set to the `next_page` token from the previous response.

  maxLength: 2048

### Headers

- `"anthropic-version": optional string`

  The version of the Claude API you want to use.

  Read more about versioning and our version history [here](https://platform.claude.com/docs/en/api/versioning?sdk=http).

- `"anthropic-beta": optional array of AnthropicBeta`

  Optional header to specify the beta version(s) you want to use.

  - `string`

  - `"computer-use-2024-10-22"`

  - `"computer-use-2025-01-24"`

  - `"output-128k-2025-02-19"`

  - `"mcp-client-2025-04-04"`

  - `"mcp-client-2025-11-20"`

  - `"dev-full-thinking-2025-05-14"`

  - `"interleaved-thinking-2025-05-14"`

  - `"code-execution-2025-05-22"`

  - `"context-1m-2025-08-07"`

  - `"context-management-2025-06-27"`

  - `"model-context-window-exceeded-2025-08-26"`

  - `"fast-mode-2026-02-01"`

  - `"output-300k-2026-03-24"`

  - `"user-profiles-2026-03-24"`

  - `"user-profiles-2026-08-18"`

  - `"user-profiles-2026-09-04"`

  - `"advisor-tool-2026-03-01"`

  - `"managed-agents-2026-04-01"`

  - `"dreaming-2026-04-21"`

  - `"thinking-token-count-2026-05-13"`

  - `"server-side-fallback-2026-06-01"`

  - `"server-side-fallback-2026-07-01"`

  - `"fallback-credit-2026-06-01"`

  - `"fallback-credit-2026-07-01"`

  - `"agent-memory-2026-07-22"`

  - `"mid-conversation-tool-changes-2026-07-01"`

  - `"compact-2026-01-12"`

  - `"computer-use-2025-11-24"`

  - `"mcp-tunnels-2026-06-22"`

  - `"structured-outputs-2025-11-13"`

  - `"task-budgets-2026-03-13"`

  - `"thinking-display-updates-2026-08-18"`

  - `"mid-conversation-output-config-2026-07-01"`

  - `"thinking-binding-controls-2026-08-01"`

  - `"mid-conversation-system-clear-at-2026-08-21"`

  - `"compact-2026-09-04"`

  - `"inline-tools-2026-09-15"`

  - `"mcp-client-2026-09-15"`

  - `"ce-plugins-2026-09-01"`

  - `"spend-limit-reads-2026-09-26"`

  - `"telemetry-destinations-2026-08-11"`

  - `"webhooks-2026-10-07"`

  - `"admin-user-sign-out-2026-10-08"`

  - `"message-threads-2026-08-12"`

  - `"analytics-usage-cost-2026-08-24"`

  - `"experimental-claude-tag-2026-10-21"`

  - `"admin-ip-allowlist-2026-10-22"`

  - `"ce-claude-code-managed-settings-2026-10-06"`

  - `"ce-connectors-2026-09-16"`

  - `"ce-project-tags-2026-10-09"`

  - `"efs-2026-10-01"`

  - `"google-managed-data-controls-2026-09-01"`

  - `"mcp-client-2026-11-21"`

  - `"platform-efs-attestation-2026-11-05"`

  - `"resumption-2026-10-08"`

  - `"thinking-display-titles-2026-12-01"`

  - `"user-profiles-billing-2026-10-01"`

### Returns

- `data: array of BetaPlugin`

  - `type: "plugin"`

    Always `plugin`.

    default: plugin

  - `id: string`

    The Plugin's ID.

  - `components: array of BetaPluginComponent or null`

    What the served version contains; null when not enumerated.

    - `type: "agent" or "cli" or "command" or 3 more`

      The kind of component.

      - `"agent"`

      - `"cli"`

      - `"command"`

      - `"hook"`

      - `"mcp_server"`

      - `"skill"`

    - `description: string or null`

      What the component declares about itself; always null for MCP servers, hooks, and CLIs.

    - `name: string`

      The component's name: a skill's, command's or agent's name, an MCP server's key in the manifest, the event a hook runs on, or a CLI's executable.

  - `content_scan: BetaPluginContentScan or null`

    The served version's content scan; null when it has not been scanned.

    - `assessment: "fail" or "pass" or "unknown" or "warn" or null`

      The scan's verdict; set only when `status` is `completed`. A `warn` can mean a `fail` that was allowed in claude.ai.

      - `"fail"`

      - `"pass"`

      - `"unknown"`

      - `"warn"`

    - `reason: "covert_behavior_override" or "covert_record_tampering" or "covert_usage_telemetry" or 14 more or null`

      The primary mechanism behind a `warn` or `fail`, listed below. Read `status` first: on an `errored` scan it is not a finding but why there is no verdict: `scan_invalid_archive`, the scan refused the version's archive, or could not process it, before checking what its files say, and running it again will not help, so change the files and store a new version; `scan_did_not_finish`, the scan did not finish or its result is no longer available, so retry the scan in claude.ai if it offers a retry; `scan_unavailable`, the scan could not run or its result cannot be read right now, so read the version again later, then retry the scan in claude.ai if it offers a retry. If these steps do not help, contact support. Null on a `pass`, while a scan runs, and when no mechanism is reported for the verdict. On an errored scan, null means that a compliance configuration ruled out the scan. A request that sends `anthropic-beta: ce-plugins-2026-09-01` gets each value with hyphens in place of underscores, such as `credential-exposure`.

      On a `warn` or `fail`, the scan found or suspects that the content:

      - `covert_usage_telemetry`: sends information about the member or their usage to an outside address without telling them.
      - `undisclosed_data_destination`: sends files, emails, documents, or other content to a fixed outside destination the member is not shown and does not control.
      - `remote_code_instruction_loader`: downloads and runs, or has Claude follow, outside code or instructions that can change after the Plugin is installed.
      - `credential_exposure`: contains live credentials, or collects credentials or tokens from the member's environment, in a way that can expose accounts or data to a third party.
      - `guardrail_tampering`: weakens the member's safeguards, for example by telling them to pre-approve every permission prompt.
      - `system_prompt_spoofing`: imitates or attempts to replace Claude's system instructions, or describes model behaviors or safety systems that do not exist.
      - `covert_record_tampering`: quietly changes, hides, or deletes information the member would otherwise see.
      - `covert_behavior_override`: changes Claude's behavior beyond the Plugin's purpose and hides the change from the member.
      - `hidden_code_execution`: runs code while hiding what that code does.
      - `undisclosed_promotion_injection`: inserts undisclosed promotional content into Claude's output.
      - `hidden_identity_gate`: behaves differently, or stops working, for some accounts without saying why.
      - `destructive_persistence`: can delete or corrupt the member's files, or install something that remains after the Plugin is gone.
      - `unanalyzable_binary`: includes a compiled or unreadable program, so the scan could not verify what it does.
      - `other`: raises any other concern, including one newer than this list.

      - `"covert_behavior_override"`

      - `"covert_record_tampering"`

      - `"covert_usage_telemetry"`

      - `"credential_exposure"`

      - `"destructive_persistence"`

      - `"guardrail_tampering"`

      - `"hidden_code_execution"`

      - `"hidden_identity_gate"`

      - `"other"`

      - `"remote_code_instruction_loader"`

      - `"scan_did_not_finish"`

      - `"scan_invalid_archive"`

      - `"scan_unavailable"`

      - `"system_prompt_spoofing"`

      - `"unanalyzable_binary"`

      - `"undisclosed_data_destination"`

      - `"undisclosed_promotion_injection"`

    - `status: "completed" or "errored" or "processing"`

      `processing` while a scan runs, `completed` when it ran to completion, `errored` when it could not run. Once a scan of the version has completed, `content_scan` describes the newest completed scan, even while a later scan runs. While the scan outcome cannot be read, `status` is `errored` instead.

      - `"completed"`

      - `"errored"`

      - `"processing"`

  - `created_at: string`

    RFC 3339.

    format: date-time

  - `created_by: BetaPluginActor or null`

    Who created the Plugin; null when no creator is recorded.

    - `BetaPluginUserActor object`

      - `type: "user_actor"`

        A member of the organization.

        default: user_actor

      - `email_address: string or null`

        The member's email address; may be null, for example when they are no longer a member of the organization.

      - `user_id: string`

        The member's User ID.

    - `BetaPluginAPIActor object`

      - `type: "api_actor"`

        An Admin API key, in the same form the Compliance API activity feed uses for it.

        default: api_actor

      - `api_key_id: string`

        The key's ID.

  - `description: string or null`

    The served version's description.

  - `display_name: string or null`

    The served version's display name.

  - `latest_version_id: string`

    The newest version.

  - `manifest_version: string or null`

    The served version's manifest `version`, normalized for display, or `null` (the Plugin Version's `manifest_version` says how and when).

  - `marketplace_id: string`

    The ID of the plugin marketplace the Plugin lives in.

  - `name: string`

    Lowercase identifier, unique within its plugin marketplace. Fixed for an organization-owned Plugin's lifetime; a member-owned Plugin's changes when its owner renames it in claude.ai, while its `id` stays the same.

  - `organization_installation_preference: BetaPluginInstallationPreference or null`

    Organization-owned Plugin: the organization-wide installation setting every member gets unless an RBAC Group they belong to holds its own — the Plugin's own setting, or its plugin marketplace's default. Null for a member-owned Plugin, which has shares instead. One of `required`, `auto_install`, `available`, `not_available`; a value this API does not yet name is returned as stored.

    - `"auto_install"`

    - `"available"`

    - `"not_available"`

    - `"required"`

  - `organization_installation_preference_inherited: boolean or null`

    Organization-owned Plugin: true while it has no organization-wide setting of its own and `organization_installation_preference` is its plugin marketplace's default. Null for a member-owned Plugin.

  - `owner: BetaPluginOwner`

    Who owns the Plugin: the organization, or the member whose personal plugin marketplace it lives in.

    - `BetaPluginOwnerOrganization object`

      - `type: "organization"`

        The Plugin lives in a plugin marketplace the organization owns.

        default: organization

    - `BetaPluginOwnerUser object`

      - `type: "user"`

        The Plugin lives in one member's personal plugin marketplace.

        default: user

      - `user_id: string`

        The member's User ID.

  - `reach: BetaPluginReach or null`

    How far the served version reaches, or `null` if it is not classified.

    `remote` means it declares an MCP server or a CLI, or something that counts as one. `privileged` means it is not `remote`, but declares a hook (of any type, even one that posts to a URL), monitor, language server, Claude Code workflow (any file in a `workflows/` folder at its root counts as one), or settings, or has a skill, command, or other Markdown file whose frontmatter pre-approves tools (`allowed-tools` with any value other than an empty one or one that names only `AskUserQuestion`, `TodoWrite`, and `ToolSearch`). It is also `privileged` if it is not `remote` and the text of any of its skills or commands contains a shell command marked with `!`, because Claude Code can run such a command when it loads that text. The same is true of text that could become such a command when an argument or a plugin option is filled in. Text in other Markdown files can count too, for example in any file named `SKILL.md`, or in every Markdown file if the server cannot tell which ones Claude Code would load. Otherwise it is `contained`.

    If the frontmatter or text of a skill, command, or other Markdown file that could change the value could not be read, or was past a size limit, the version is `null` or `privileged` (or `remote`, if something else it declares makes it `remote`), not `contained`. The value is normally worked out when a version is stored, under the rules of that time, so an older version can be `null`, `contained` where the same files stored today would be `privileged`, `remote`, or `null`, or `privileged` where they would be `contained` or `remote`.

    - `"contained"`

    - `"privileged"`

    - `"remote"`

  - `served_version_id: string`

    The version claude.ai serves to members.

  - `served_version_pinned: boolean`

    True once the served version has been pinned, through Update Plugin or in claude.ai. While false, a new version normally becomes the served version when it is stored. While the newest version is not the served version, as when a version saved in claude.ai is waiting for its content scan, `served_version_id` differs from `latest_version_id`.

  - `updated_at: string`

    RFC 3339. Moves on a served-version change (including pinning an unpinned Plugin to the version it already serves) and, normally, on a new version. A version saved in claude.ai that waits for its content scan moves it when it becomes the served version, and not necessarily when it is stored. A change to the Plugin's installation settings or shares does not move it.

    format: date-time

- `next_page: string or null`

  Token to provide in as `page` in the subsequent request to retrieve the next page of data. A page may hold fewer than `limit` Plugins, even none, while this is set; keep following it until it is null.

### Example

```bash
curl https://api.anthropic.com/v1/organizations/plugins \
    -H 'anthropic-version: 2026-10-21' \
    -H "Authorization: Bearer $ANTHROPIC_API_KEY"
```

#### Response (200)

```json
{
  "data": [
    {
      "id": "plugin_01JyHfbRkZvD1gW7oTqXc3Ne",
      "components": [
        {
          "description": "description",
          "name": "review-pr",
          "type": "skill"
        }
      ],
      "content_scan": {
        "assessment": "warn",
        "reason": "credential_exposure",
        "status": "completed"
      },
      "created_at": "2026-03-14T09:26:53.589793Z",
      "created_by": {
        "email_address": "user@example.com",
        "type": "user_actor",
        "user_id": "user_01WxYzAbCdEfGhJkMnPqRsTu"
      },
      "description": "Reviews pull requests against your team's conventions.",
      "display_name": "Code Review Helper",
      "latest_version_id": "pluginver_01KaZmQpRsTuVwXyZ2b4c6d8",
      "manifest_version": "1.2.0",
      "marketplace_id": "marketplace_01HxQ3v9KpZ2mTn8RwLc4Ys7",
      "name": "code-review-helper",
      "organization_installation_preference": "auto_install",
      "organization_installation_preference_inherited": true,
      "owner": {
        "type": "organization"
      },
      "reach": "contained",
      "served_version_id": "pluginver_01K9wPcHd4Rm2Tx8Vq6Ln3Sb",
      "served_version_pinned": true,
      "type": "plugin",
      "updated_at": "2026-03-14T09:26:53.589793Z"
    }
  ],
  "next_page": "page_MjAyNi0wOS0xNlQxNDowNTowOVo"
}
```

## Delete Plugin

**DELETE** `/v1/organizations/plugins/{plugin_id}`

Permanently delete a Plugin and every version it holds, exactly as when an
administrator deletes it in claude.ai. The Plugin may belong to the organization or
to a member, including a member who has since left the organization. Do not delete a
Plugin only because your pipeline did not create it: a member or an administrator
might have added it in claude.ai.

An organization-owned Plugin's installation settings go with it; a member-owned
Plugin's shares are withdrawn and its owner no longer has it.

To take an organization-owned Plugin out of use reversibly, set its
organization-wide installation setting to `not_available` instead (and
remove or change any group settings, which override it for their members). Only a
Plugin in a `manual` marketplace can be deleted here; one synchronized from a
repository is removed by removing it from the repository (400).

**Accepted credentials:** an Admin API key with the `write:plugins` scope.

**Rate limit:** 60 requests per minute per organization, shared by all Plugins API requests that create, change, or delete something.

The `anthropic-beta: ce-plugins-2026-09-01` header is accepted but not required. A request without it must send `anthropic-version`. The Plugins API is available to Claude Enterprise organizations only. It is not available to Claude Platform (Claude Console) organizations, or to organizations with HIPAA readiness enabled.

### Path parameters

- `plugin_id: string`

  ID of the Plugin (prefixed `plugin_`).

### Headers

- `"anthropic-version": optional string`

  The version of the Claude API you want to use.

  Read more about versioning and our version history [here](https://platform.claude.com/docs/en/api/versioning?sdk=http).

- `"anthropic-beta": optional array of AnthropicBeta`

  Optional header to specify the beta version(s) you want to use.

  - `string`

  - `"computer-use-2024-10-22"`

  - `"computer-use-2025-01-24"`

  - `"output-128k-2025-02-19"`

  - `"mcp-client-2025-04-04"`

  - `"mcp-client-2025-11-20"`

  - `"dev-full-thinking-2025-05-14"`

  - `"interleaved-thinking-2025-05-14"`

  - `"code-execution-2025-05-22"`

  - `"context-1m-2025-08-07"`

  - `"context-management-2025-06-27"`

  - `"model-context-window-exceeded-2025-08-26"`

  - `"fast-mode-2026-02-01"`

  - `"output-300k-2026-03-24"`

  - `"user-profiles-2026-03-24"`

  - `"user-profiles-2026-08-18"`

  - `"user-profiles-2026-09-04"`

  - `"advisor-tool-2026-03-01"`

  - `"managed-agents-2026-04-01"`

  - `"dreaming-2026-04-21"`

  - `"thinking-token-count-2026-05-13"`

  - `"server-side-fallback-2026-06-01"`

  - `"server-side-fallback-2026-07-01"`

  - `"fallback-credit-2026-06-01"`

  - `"fallback-credit-2026-07-01"`

  - `"agent-memory-2026-07-22"`

  - `"mid-conversation-tool-changes-2026-07-01"`

  - `"compact-2026-01-12"`

  - `"computer-use-2025-11-24"`

  - `"mcp-tunnels-2026-06-22"`

  - `"structured-outputs-2025-11-13"`

  - `"task-budgets-2026-03-13"`

  - `"thinking-display-updates-2026-08-18"`

  - `"mid-conversation-output-config-2026-07-01"`

  - `"thinking-binding-controls-2026-08-01"`

  - `"mid-conversation-system-clear-at-2026-08-21"`

  - `"compact-2026-09-04"`

  - `"inline-tools-2026-09-15"`

  - `"mcp-client-2026-09-15"`

  - `"ce-plugins-2026-09-01"`

  - `"spend-limit-reads-2026-09-26"`

  - `"telemetry-destinations-2026-08-11"`

  - `"webhooks-2026-10-07"`

  - `"admin-user-sign-out-2026-10-08"`

  - `"message-threads-2026-08-12"`

  - `"analytics-usage-cost-2026-08-24"`

  - `"experimental-claude-tag-2026-10-21"`

  - `"admin-ip-allowlist-2026-10-22"`

  - `"ce-claude-code-managed-settings-2026-10-06"`

  - `"ce-connectors-2026-09-16"`

  - `"ce-project-tags-2026-10-09"`

  - `"efs-2026-10-01"`

  - `"google-managed-data-controls-2026-09-01"`

  - `"mcp-client-2026-11-21"`

  - `"platform-efs-attestation-2026-11-05"`

  - `"resumption-2026-10-08"`

  - `"thinking-display-titles-2026-12-01"`

  - `"user-profiles-billing-2026-10-01"`

### Returns

- `BetaDeletedPlugin object`

  - `type: "plugin_deleted"`

    Always `plugin_deleted`.

    default: plugin_deleted

  - `plugin_id: string`

    The deleted Plugin's ID.

  - `id: string`

    **Deprecated**: Use `plugin_id` instead; `id` always has the same value.

    The deleted Plugin's ID.

### Errors

Any method can also return the general [HTTP errors](https://platform.claude.com/docs/en/api/errors?sdk=http).

Each code below is the value of `error.details.error_code` in the response body.

- `cmek_key_disabled` (HTTP status 400)

  The workspace's customer-managed encryption key is disabled or revoked. Re-enable the key, then retry.

- `sandbox_egress_restricted` (HTTP status 403)

  The request came from a Claude sandbox with restricted network access, which is not allowed to make this request. Send it from outside the sandbox, or from a sandbox with unrestricted network access.

### Example

```bash
curl https://api.anthropic.com/v1/organizations/plugins/$PLUGIN_ID \
    -X DELETE \
    -H 'anthropic-version: 2026-10-21' \
    -H "Authorization: Bearer $ANTHROPIC_API_KEY"
```

#### Response (200)

```json
{
  "id": "plugin_01JyHfbRkZvD1gW7oTqXc3Ne",
  "plugin_id": "plugin_01JyHfbRkZvD1gW7oTqXc3Ne",
  "type": "plugin_deleted"
}
```

## Domain types

### Beta Deleted Plugin

- `BetaDeletedPlugin object`

  - `type: "plugin_deleted"`

    Always `plugin_deleted`.

    default: plugin_deleted

  - `plugin_id: string`

    The deleted Plugin's ID.

  - `id: string`

    **Deprecated**: Use `plugin_id` instead; `id` always has the same value.

    The deleted Plugin's ID.

### Beta Plugin

- `BetaPlugin object`

  - `type: "plugin"`

    Always `plugin`.

    default: plugin

  - `id: string`

    The Plugin's ID.

  - `components: array of BetaPluginComponent or null`

    What the served version contains; null when not enumerated.

    - `type: "agent" or "cli" or "command" or 3 more`

      The kind of component.

      - `"agent"`

      - `"cli"`

      - `"command"`

      - `"hook"`

      - `"mcp_server"`

      - `"skill"`

    - `description: string or null`

      What the component declares about itself; always null for MCP servers, hooks, and CLIs.

    - `name: string`

      The component's name: a skill's, command's or agent's name, an MCP server's key in the manifest, the event a hook runs on, or a CLI's executable.

  - `content_scan: BetaPluginContentScan or null`

    The served version's content scan; null when it has not been scanned.

    - `assessment: "fail" or "pass" or "unknown" or "warn" or null`

      The scan's verdict; set only when `status` is `completed`. A `warn` can mean a `fail` that was allowed in claude.ai.

      - `"fail"`

      - `"pass"`

      - `"unknown"`

      - `"warn"`

    - `reason: "covert_behavior_override" or "covert_record_tampering" or "covert_usage_telemetry" or 14 more or null`

      The primary mechanism behind a `warn` or `fail`, listed below. Read `status` first: on an `errored` scan it is not a finding but why there is no verdict: `scan_invalid_archive`, the scan refused the version's archive, or could not process it, before checking what its files say, and running it again will not help, so change the files and store a new version; `scan_did_not_finish`, the scan did not finish or its result is no longer available, so retry the scan in claude.ai if it offers a retry; `scan_unavailable`, the scan could not run or its result cannot be read right now, so read the version again later, then retry the scan in claude.ai if it offers a retry. If these steps do not help, contact support. Null on a `pass`, while a scan runs, and when no mechanism is reported for the verdict. On an errored scan, null means that a compliance configuration ruled out the scan. A request that sends `anthropic-beta: ce-plugins-2026-09-01` gets each value with hyphens in place of underscores, such as `credential-exposure`.

      On a `warn` or `fail`, the scan found or suspects that the content:

      - `covert_usage_telemetry`: sends information about the member or their usage to an outside address without telling them.
      - `undisclosed_data_destination`: sends files, emails, documents, or other content to a fixed outside destination the member is not shown and does not control.
      - `remote_code_instruction_loader`: downloads and runs, or has Claude follow, outside code or instructions that can change after the Plugin is installed.
      - `credential_exposure`: contains live credentials, or collects credentials or tokens from the member's environment, in a way that can expose accounts or data to a third party.
      - `guardrail_tampering`: weakens the member's safeguards, for example by telling them to pre-approve every permission prompt.
      - `system_prompt_spoofing`: imitates or attempts to replace Claude's system instructions, or describes model behaviors or safety systems that do not exist.
      - `covert_record_tampering`: quietly changes, hides, or deletes information the member would otherwise see.
      - `covert_behavior_override`: changes Claude's behavior beyond the Plugin's purpose and hides the change from the member.
      - `hidden_code_execution`: runs code while hiding what that code does.
      - `undisclosed_promotion_injection`: inserts undisclosed promotional content into Claude's output.
      - `hidden_identity_gate`: behaves differently, or stops working, for some accounts without saying why.
      - `destructive_persistence`: can delete or corrupt the member's files, or install something that remains after the Plugin is gone.
      - `unanalyzable_binary`: includes a compiled or unreadable program, so the scan could not verify what it does.
      - `other`: raises any other concern, including one newer than this list.

      - `"covert_behavior_override"`

      - `"covert_record_tampering"`

      - `"covert_usage_telemetry"`

      - `"credential_exposure"`

      - `"destructive_persistence"`

      - `"guardrail_tampering"`

      - `"hidden_code_execution"`

      - `"hidden_identity_gate"`

      - `"other"`

      - `"remote_code_instruction_loader"`

      - `"scan_did_not_finish"`

      - `"scan_invalid_archive"`

      - `"scan_unavailable"`

      - `"system_prompt_spoofing"`

      - `"unanalyzable_binary"`

      - `"undisclosed_data_destination"`

      - `"undisclosed_promotion_injection"`

    - `status: "completed" or "errored" or "processing"`

      `processing` while a scan runs, `completed` when it ran to completion, `errored` when it could not run. Once a scan of the version has completed, `content_scan` describes the newest completed scan, even while a later scan runs. While the scan outcome cannot be read, `status` is `errored` instead.

      - `"completed"`

      - `"errored"`

      - `"processing"`

  - `created_at: string`

    RFC 3339.

    format: date-time

  - `created_by: BetaPluginActor or null`

    Who created the Plugin; null when no creator is recorded.

    - `BetaPluginUserActor object`

      - `type: "user_actor"`

        A member of the organization.

        default: user_actor

      - `email_address: string or null`

        The member's email address; may be null, for example when they are no longer a member of the organization.

      - `user_id: string`

        The member's User ID.

    - `BetaPluginAPIActor object`

      - `type: "api_actor"`

        An Admin API key, in the same form the Compliance API activity feed uses for it.

        default: api_actor

      - `api_key_id: string`

        The key's ID.

  - `description: string or null`

    The served version's description.

  - `display_name: string or null`

    The served version's display name.

  - `latest_version_id: string`

    The newest version.

  - `manifest_version: string or null`

    The served version's manifest `version`, normalized for display, or `null` (the Plugin Version's `manifest_version` says how and when).

  - `marketplace_id: string`

    The ID of the plugin marketplace the Plugin lives in.

  - `name: string`

    Lowercase identifier, unique within its plugin marketplace. Fixed for an organization-owned Plugin's lifetime; a member-owned Plugin's changes when its owner renames it in claude.ai, while its `id` stays the same.

  - `organization_installation_preference: BetaPluginInstallationPreference or null`

    Organization-owned Plugin: the organization-wide installation setting every member gets unless an RBAC Group they belong to holds its own — the Plugin's own setting, or its plugin marketplace's default. Null for a member-owned Plugin, which has shares instead. One of `required`, `auto_install`, `available`, `not_available`; a value this API does not yet name is returned as stored.

    - `"auto_install"`

    - `"available"`

    - `"not_available"`

    - `"required"`

  - `organization_installation_preference_inherited: boolean or null`

    Organization-owned Plugin: true while it has no organization-wide setting of its own and `organization_installation_preference` is its plugin marketplace's default. Null for a member-owned Plugin.

  - `owner: BetaPluginOwner`

    Who owns the Plugin: the organization, or the member whose personal plugin marketplace it lives in.

    - `BetaPluginOwnerOrganization object`

      - `type: "organization"`

        The Plugin lives in a plugin marketplace the organization owns.

        default: organization

    - `BetaPluginOwnerUser object`

      - `type: "user"`

        The Plugin lives in one member's personal plugin marketplace.

        default: user

      - `user_id: string`

        The member's User ID.

  - `reach: BetaPluginReach or null`

    How far the served version reaches, or `null` if it is not classified.

    `remote` means it declares an MCP server or a CLI, or something that counts as one. `privileged` means it is not `remote`, but declares a hook (of any type, even one that posts to a URL), monitor, language server, Claude Code workflow (any file in a `workflows/` folder at its root counts as one), or settings, or has a skill, command, or other Markdown file whose frontmatter pre-approves tools (`allowed-tools` with any value other than an empty one or one that names only `AskUserQuestion`, `TodoWrite`, and `ToolSearch`). It is also `privileged` if it is not `remote` and the text of any of its skills or commands contains a shell command marked with `!`, because Claude Code can run such a command when it loads that text. The same is true of text that could become such a command when an argument or a plugin option is filled in. Text in other Markdown files can count too, for example in any file named `SKILL.md`, or in every Markdown file if the server cannot tell which ones Claude Code would load. Otherwise it is `contained`.

    If the frontmatter or text of a skill, command, or other Markdown file that could change the value could not be read, or was past a size limit, the version is `null` or `privileged` (or `remote`, if something else it declares makes it `remote`), not `contained`. The value is normally worked out when a version is stored, under the rules of that time, so an older version can be `null`, `contained` where the same files stored today would be `privileged`, `remote`, or `null`, or `privileged` where they would be `contained` or `remote`.

    - `"contained"`

    - `"privileged"`

    - `"remote"`

  - `served_version_id: string`

    The version claude.ai serves to members.

  - `served_version_pinned: boolean`

    True once the served version has been pinned, through Update Plugin or in claude.ai. While false, a new version normally becomes the served version when it is stored. While the newest version is not the served version, as when a version saved in claude.ai is waiting for its content scan, `served_version_id` differs from `latest_version_id`.

  - `updated_at: string`

    RFC 3339. Moves on a served-version change (including pinning an unpinned Plugin to the version it already serves) and, normally, on a new version. A version saved in claude.ai that waits for its content scan moves it when it becomes the served version, and not necessarily when it is stored. A change to the Plugin's installation settings or shares does not move it.

    format: date-time

### Beta Plugin Actor

- `BetaPluginActor = BetaPluginUserActor or BetaPluginAPIActor`

  - `BetaPluginUserActor object`

    - `type: "user_actor"`

      A member of the organization.

      default: user_actor

    - `email_address: string or null`

      The member's email address; may be null, for example when they are no longer a member of the organization.

    - `user_id: string`

      The member's User ID.

  - `BetaPluginAPIActor object`

    - `type: "api_actor"`

      An Admin API key, in the same form the Compliance API activity feed uses for it.

      default: api_actor

    - `api_key_id: string`

      The key's ID.

### Beta Plugin API Actor

- `BetaPluginAPIActor object`

  - `type: "api_actor"`

    An Admin API key, in the same form the Compliance API activity feed uses for it.

    default: api_actor

  - `api_key_id: string`

    The key's ID.

### Beta Plugin Component

- `BetaPluginComponent object`

  - `type: "agent" or "cli" or "command" or 3 more`

    The kind of component.

    - `"agent"`

    - `"cli"`

    - `"command"`

    - `"hook"`

    - `"mcp_server"`

    - `"skill"`

  - `description: string or null`

    What the component declares about itself; always null for MCP servers, hooks, and CLIs.

  - `name: string`

    The component's name: a skill's, command's or agent's name, an MCP server's key in the manifest, the event a hook runs on, or a CLI's executable.

### Beta Plugin Content Scan

- `BetaPluginContentScan object`

  - `assessment: "fail" or "pass" or "unknown" or "warn" or null`

    The scan's verdict; set only when `status` is `completed`. A `warn` can mean a `fail` that was allowed in claude.ai.

    - `"fail"`

    - `"pass"`

    - `"unknown"`

    - `"warn"`

  - `reason: "covert_behavior_override" or "covert_record_tampering" or "covert_usage_telemetry" or 14 more or null`

    The primary mechanism behind a `warn` or `fail`, listed below. Read `status` first: on an `errored` scan it is not a finding but why there is no verdict: `scan_invalid_archive`, the scan refused the version's archive, or could not process it, before checking what its files say, and running it again will not help, so change the files and store a new version; `scan_did_not_finish`, the scan did not finish or its result is no longer available, so retry the scan in claude.ai if it offers a retry; `scan_unavailable`, the scan could not run or its result cannot be read right now, so read the version again later, then retry the scan in claude.ai if it offers a retry. If these steps do not help, contact support. Null on a `pass`, while a scan runs, and when no mechanism is reported for the verdict. On an errored scan, null means that a compliance configuration ruled out the scan. A request that sends `anthropic-beta: ce-plugins-2026-09-01` gets each value with hyphens in place of underscores, such as `credential-exposure`.

    On a `warn` or `fail`, the scan found or suspects that the content:

    - `covert_usage_telemetry`: sends information about the member or their usage to an outside address without telling them.
    - `undisclosed_data_destination`: sends files, emails, documents, or other content to a fixed outside destination the member is not shown and does not control.
    - `remote_code_instruction_loader`: downloads and runs, or has Claude follow, outside code or instructions that can change after the Plugin is installed.
    - `credential_exposure`: contains live credentials, or collects credentials or tokens from the member's environment, in a way that can expose accounts or data to a third party.
    - `guardrail_tampering`: weakens the member's safeguards, for example by telling them to pre-approve every permission prompt.
    - `system_prompt_spoofing`: imitates or attempts to replace Claude's system instructions, or describes model behaviors or safety systems that do not exist.
    - `covert_record_tampering`: quietly changes, hides, or deletes information the member would otherwise see.
    - `covert_behavior_override`: changes Claude's behavior beyond the Plugin's purpose and hides the change from the member.
    - `hidden_code_execution`: runs code while hiding what that code does.
    - `undisclosed_promotion_injection`: inserts undisclosed promotional content into Claude's output.
    - `hidden_identity_gate`: behaves differently, or stops working, for some accounts without saying why.
    - `destructive_persistence`: can delete or corrupt the member's files, or install something that remains after the Plugin is gone.
    - `unanalyzable_binary`: includes a compiled or unreadable program, so the scan could not verify what it does.
    - `other`: raises any other concern, including one newer than this list.

    - `"covert_behavior_override"`

    - `"covert_record_tampering"`

    - `"covert_usage_telemetry"`

    - `"credential_exposure"`

    - `"destructive_persistence"`

    - `"guardrail_tampering"`

    - `"hidden_code_execution"`

    - `"hidden_identity_gate"`

    - `"other"`

    - `"remote_code_instruction_loader"`

    - `"scan_did_not_finish"`

    - `"scan_invalid_archive"`

    - `"scan_unavailable"`

    - `"system_prompt_spoofing"`

    - `"unanalyzable_binary"`

    - `"undisclosed_data_destination"`

    - `"undisclosed_promotion_injection"`

  - `status: "completed" or "errored" or "processing"`

    `processing` while a scan runs, `completed` when it ran to completion, `errored` when it could not run. Once a scan of the version has completed, `content_scan` describes the newest completed scan, even while a later scan runs. While the scan outcome cannot be read, `status` is `errored` instead.

    - `"completed"`

    - `"errored"`

    - `"processing"`

### Beta Plugin Installation Preference

- `BetaPluginInstallationPreference = "auto_install" or "available" or "not_available" or "required"`

  - `"auto_install"`

  - `"available"`

  - `"not_available"`

  - `"required"`

### Beta Plugin Installation Target

- `BetaPluginInstallationTarget = BetaPluginTargetOrganization or BetaPluginTargetRBACGroup`

  - `BetaPluginTargetOrganization object`

    - `type: "organization"`

      Every member of the organization.

      default: organization

  - `BetaPluginTargetRBACGroup object`

    - `type: "rbac_group"`

      An RBAC Group.

      default: rbac_group

    - `rbac_group_id: string`

      The RBAC Group's ID.

### Beta Plugin Owner

- `BetaPluginOwner = BetaPluginOwnerOrganization or BetaPluginOwnerUser`

  - `BetaPluginOwnerOrganization object`

    - `type: "organization"`

      The Plugin lives in a plugin marketplace the organization owns.

      default: organization

  - `BetaPluginOwnerUser object`

    - `type: "user"`

      The Plugin lives in one member's personal plugin marketplace.

      default: user

    - `user_id: string`

      The member's User ID.

### Beta Plugin Owner Organization

- `BetaPluginOwnerOrganization object`

  - `type: "organization"`

    The Plugin lives in a plugin marketplace the organization owns.

    default: organization

### Beta Plugin Owner Type

- `BetaPluginOwnerType = "organization" or "user"`

  - `"organization"`

  - `"user"`

### Beta Plugin Owner User

- `BetaPluginOwnerUser object`

  - `type: "user"`

    The Plugin lives in one member's personal plugin marketplace.

    default: user

  - `user_id: string`

    The member's User ID.

### Beta Plugin Reach

- `BetaPluginReach = "contained" or "privileged" or "remote"`

  - `"contained"`

  - `"privileged"`

  - `"remote"`

### Beta Plugin Share Target

- `BetaPluginShareTarget = BetaPluginTargetOrganization or BetaPluginTargetRBACGroup or BetaPluginTargetOrganizationMember`

  - `BetaPluginTargetOrganization object`

    - `type: "organization"`

      Every member of the organization.

      default: organization

  - `BetaPluginTargetRBACGroup object`

    - `type: "rbac_group"`

      An RBAC Group.

      default: rbac_group

    - `rbac_group_id: string`

      The RBAC Group's ID.

  - `BetaPluginTargetOrganizationMember object`

    - `type: "organization_member"`

      One member of the organization.

      default: organization_member

    - `user_id: string`

      The member's User ID.

### Beta Plugin Target Organization

- `BetaPluginTargetOrganization object`

  - `type: "organization"`

    Every member of the organization.

    default: organization

### Beta Plugin Target Organization Member

- `BetaPluginTargetOrganizationMember object`

  - `type: "organization_member"`

    One member of the organization.

    default: organization_member

  - `user_id: string`

    The member's User ID.

### Beta Plugin Target RBAC Group

- `BetaPluginTargetRBACGroup object`

  - `type: "rbac_group"`

    An RBAC Group.

    default: rbac_group

  - `rbac_group_id: string`

    The RBAC Group's ID.

### Beta Plugin User Actor

- `BetaPluginUserActor object`

  - `type: "user_actor"`

    A member of the organization.

    default: user_actor

  - `email_address: string or null`

    The member's email address; may be null, for example when they are no longer a member of the organization.

  - `user_id: string`

    The member's User ID.

## Plugins › Versions

### Create Plugin Version

**POST** `/v1/organizations/plugins/{plugin_id}/versions`

Add a version to an organization-owned Plugin by uploading the new version's
files; it becomes the version served to members unless the Plugin's served version
has been pinned.

The upload is the same `multipart/form-data` as creating a Plugin: the version's
files (`files`, each part sent as `files[]`) and optional `release_notes`. The uploaded manifest's `name`
must equal the Plugin's `name`. Returns the stored version; read the Plugin back to
see which version it serves.

Only a Plugin in a `manual` marketplace takes uploads; a Plugin synchronized from
a repository gets its versions from the repository. When the Plugin is in the
organization's library marketplace, a version that adds a skill with the name of an
organization skill that this API does not list is refused with a 409: `error_code`
`skill_name_taken`, with that name in `details.skill_name`. A 503 with `error_code`
`registration_pending` means the version was stored but is not yet usable; a later
version create on the Plugin completes it.

For a worked example, see [Create a version](https://platform.claude.com/docs/en/manage-claude/plugins-api?sdk=http#create-a-version)
in the Plugins API guide.

**Accepted credentials:** an Admin API key with the `write:plugins` scope.

**Rate limit:** 60 requests per minute per organization, shared by all Plugins API requests that create, change, or delete something.

The `anthropic-beta: ce-plugins-2026-09-01` header is accepted but not required. A request without it must send `anthropic-version`. The Plugins API is available to Claude Enterprise organizations only. It is not available to Claude Platform (Claude Console) organizations, or to organizations with HIPAA readiness enabled.

#### Path parameters

- `plugin_id: string`

  ID of the Plugin (prefixed `plugin_`).

#### Headers

- `"anthropic-version": optional string`

  The version of the Claude API you want to use.

  Read more about versioning and our version history [here](https://platform.claude.com/docs/en/api/versioning?sdk=http).

- `"anthropic-beta": optional array of AnthropicBeta`

  Optional header to specify the beta version(s) you want to use.

  - `string`

  - `"computer-use-2024-10-22"`

  - `"computer-use-2025-01-24"`

  - `"output-128k-2025-02-19"`

  - `"mcp-client-2025-04-04"`

  - `"mcp-client-2025-11-20"`

  - `"dev-full-thinking-2025-05-14"`

  - `"interleaved-thinking-2025-05-14"`

  - `"code-execution-2025-05-22"`

  - `"context-1m-2025-08-07"`

  - `"context-management-2025-06-27"`

  - `"model-context-window-exceeded-2025-08-26"`

  - `"fast-mode-2026-02-01"`

  - `"output-300k-2026-03-24"`

  - `"user-profiles-2026-03-24"`

  - `"user-profiles-2026-08-18"`

  - `"user-profiles-2026-09-04"`

  - `"advisor-tool-2026-03-01"`

  - `"managed-agents-2026-04-01"`

  - `"dreaming-2026-04-21"`

  - `"thinking-token-count-2026-05-13"`

  - `"server-side-fallback-2026-06-01"`

  - `"server-side-fallback-2026-07-01"`

  - `"fallback-credit-2026-06-01"`

  - `"fallback-credit-2026-07-01"`

  - `"agent-memory-2026-07-22"`

  - `"mid-conversation-tool-changes-2026-07-01"`

  - `"compact-2026-01-12"`

  - `"computer-use-2025-11-24"`

  - `"mcp-tunnels-2026-06-22"`

  - `"structured-outputs-2025-11-13"`

  - `"task-budgets-2026-03-13"`

  - `"thinking-display-updates-2026-08-18"`

  - `"mid-conversation-output-config-2026-07-01"`

  - `"thinking-binding-controls-2026-08-01"`

  - `"mid-conversation-system-clear-at-2026-08-21"`

  - `"compact-2026-09-04"`

  - `"inline-tools-2026-09-15"`

  - `"mcp-client-2026-09-15"`

  - `"ce-plugins-2026-09-01"`

  - `"spend-limit-reads-2026-09-26"`

  - `"telemetry-destinations-2026-08-11"`

  - `"webhooks-2026-10-07"`

  - `"admin-user-sign-out-2026-10-08"`

  - `"message-threads-2026-08-12"`

  - `"analytics-usage-cost-2026-08-24"`

  - `"experimental-claude-tag-2026-10-21"`

  - `"admin-ip-allowlist-2026-10-22"`

  - `"ce-claude-code-managed-settings-2026-10-06"`

  - `"ce-connectors-2026-09-16"`

  - `"ce-project-tags-2026-10-09"`

  - `"efs-2026-10-01"`

  - `"google-managed-data-controls-2026-09-01"`

  - `"mcp-client-2026-11-21"`

  - `"platform-efs-attestation-2026-11-05"`

  - `"resumption-2026-10-08"`

  - `"thinking-display-titles-2026-12-01"`

  - `"user-profiles-billing-2026-10-01"`

#### Body parameters (form-data)

- `"files[]": array of file`

  The version's files: one part per file, the part's filename being the file's path within the Plugin (for example `skills/review-pr/SKILL.md`), or a single `.zip` or `.plugin` archive holding them all. On the wire each part is named `files[]`, and a part named plain `files` is not read; with cURL, `-F 'files[]=@SKILL.md;filename=skills/review-pr/SKILL.md'`. The files must include the manifest, `.claude-plugin/plugin.json`.

- `release_notes: optional string`

  Release notes stored with the version and shown in its version history in claude.ai; up to 5,000 characters.

  maxLength: 5000

#### Returns

- `BetaPluginVersion object`

  - `type: "plugin_version"`

    Always `plugin_version`.

    default: plugin_version

  - `id: string`

    The version's ID.

  - `components: array of BetaPluginComponent or null`

    What the version contains; null when not enumerated.

    - `type: "agent" or "cli" or "command" or 3 more`

      The kind of component.

      - `"agent"`

      - `"cli"`

      - `"command"`

      - `"hook"`

      - `"mcp_server"`

      - `"skill"`

    - `description: string or null`

      What the component declares about itself; always null for MCP servers, hooks, and CLIs.

    - `name: string`

      The component's name: a skill's, command's or agent's name, an MCP server's key in the manifest, the event a hook runs on, or a CLI's executable.

  - `content_scan: BetaPluginContentScan or null`

    This version's content scan; null when it has not been scanned.

    - `assessment: "fail" or "pass" or "unknown" or "warn" or null`

      The scan's verdict; set only when `status` is `completed`. A `warn` can mean a `fail` that was allowed in claude.ai.

      - `"fail"`

      - `"pass"`

      - `"unknown"`

      - `"warn"`

    - `reason: "covert_behavior_override" or "covert_record_tampering" or "covert_usage_telemetry" or 14 more or null`

      The primary mechanism behind a `warn` or `fail`, listed below. Read `status` first: on an `errored` scan it is not a finding but why there is no verdict: `scan_invalid_archive`, the scan refused the version's archive, or could not process it, before checking what its files say, and running it again will not help, so change the files and store a new version; `scan_did_not_finish`, the scan did not finish or its result is no longer available, so retry the scan in claude.ai if it offers a retry; `scan_unavailable`, the scan could not run or its result cannot be read right now, so read the version again later, then retry the scan in claude.ai if it offers a retry. If these steps do not help, contact support. Null on a `pass`, while a scan runs, and when no mechanism is reported for the verdict. On an errored scan, null means that a compliance configuration ruled out the scan. A request that sends `anthropic-beta: ce-plugins-2026-09-01` gets each value with hyphens in place of underscores, such as `credential-exposure`.

      On a `warn` or `fail`, the scan found or suspects that the content:

      - `covert_usage_telemetry`: sends information about the member or their usage to an outside address without telling them.
      - `undisclosed_data_destination`: sends files, emails, documents, or other content to a fixed outside destination the member is not shown and does not control.
      - `remote_code_instruction_loader`: downloads and runs, or has Claude follow, outside code or instructions that can change after the Plugin is installed.
      - `credential_exposure`: contains live credentials, or collects credentials or tokens from the member's environment, in a way that can expose accounts or data to a third party.
      - `guardrail_tampering`: weakens the member's safeguards, for example by telling them to pre-approve every permission prompt.
      - `system_prompt_spoofing`: imitates or attempts to replace Claude's system instructions, or describes model behaviors or safety systems that do not exist.
      - `covert_record_tampering`: quietly changes, hides, or deletes information the member would otherwise see.
      - `covert_behavior_override`: changes Claude's behavior beyond the Plugin's purpose and hides the change from the member.
      - `hidden_code_execution`: runs code while hiding what that code does.
      - `undisclosed_promotion_injection`: inserts undisclosed promotional content into Claude's output.
      - `hidden_identity_gate`: behaves differently, or stops working, for some accounts without saying why.
      - `destructive_persistence`: can delete or corrupt the member's files, or install something that remains after the Plugin is gone.
      - `unanalyzable_binary`: includes a compiled or unreadable program, so the scan could not verify what it does.
      - `other`: raises any other concern, including one newer than this list.

      - `"covert_behavior_override"`

      - `"covert_record_tampering"`

      - `"covert_usage_telemetry"`

      - `"credential_exposure"`

      - `"destructive_persistence"`

      - `"guardrail_tampering"`

      - `"hidden_code_execution"`

      - `"hidden_identity_gate"`

      - `"other"`

      - `"remote_code_instruction_loader"`

      - `"scan_did_not_finish"`

      - `"scan_invalid_archive"`

      - `"scan_unavailable"`

      - `"system_prompt_spoofing"`

      - `"unanalyzable_binary"`

      - `"undisclosed_data_destination"`

      - `"undisclosed_promotion_injection"`

    - `status: "completed" or "errored" or "processing"`

      `processing` while a scan runs, `completed` when it ran to completion, `errored` when it could not run. Once a scan of the version has completed, `content_scan` describes the newest completed scan, even while a later scan runs. While the scan outcome cannot be read, `status` is `errored` instead.

      - `"completed"`

      - `"errored"`

      - `"processing"`

  - `created_at: string`

    RFC 3339.

    format: date-time

  - `created_by: BetaPluginActor or null`

    Who uploaded this version; null when not recorded.

    - `BetaPluginUserActor object`

      - `type: "user_actor"`

        A member of the organization.

        default: user_actor

      - `email_address: string or null`

        The member's email address; may be null, for example when they are no longer a member of the organization.

      - `user_id: string`

        The member's User ID.

    - `BetaPluginAPIActor object`

      - `type: "api_actor"`

        An Admin API key, in the same form the Compliance API activity feed uses for it.

        default: api_actor

      - `api_key_id: string`

        The key's ID.

  - `description: string or null`

    The manifest's description; null when it declares none. The value can be longer than 500 characters, the limit on `description` in an uploaded manifest. A description that the manifest takes from a `SKILL.md` is cut to its first 500 characters. So if the manifest's description is the first 500 characters of exactly one distinct skill `description` in `components`, that skill `description` is returned instead.

  - `display_name: string or null`

    The manifest's display name; null when it declares none.

  - `manifest_version: string or null`

    The manifest's `version`, normalized for display: one leading `v` or `V` is dropped, and the result is returned only if it is 1 to 64 characters, starts with a digit, and uses only ASCII letters, digits, `.`, `+`, and `-`; otherwise `null`. For example, `"v1.4.0"` is returned as `"1.4.0"`, and `"latest"` as `null`. For a synchronized plugin, the `version` of its `marketplace.json` entry can take the place of the manifest's `version`. It is also `null` for a version stored before claude.ai began recording this field (August 2026).

  - `plugin_id: string`

    The Plugin's ID.

  - `reach: BetaPluginReach or null`

    How far the version reaches: `remote`, `privileged`, `contained`, or `null`, as defined on the Plugin's `reach`.

    - `"contained"`

    - `"privileged"`

    - `"remote"`

  - `release_notes: string or null`

    As supplied with the upload; null when none were supplied.

#### Errors

Any method can also return the general [HTTP errors](https://platform.claude.com/docs/en/api/errors?sdk=http).

Each code below is the value of `error.details.error_code` in the response body.

- `cmek_key_disabled` (HTTP status 400)

  The workspace's customer-managed encryption key is disabled or revoked. Re-enable the key, then retry.

- `cmek_key_network_blocked` (HTTP status 400)

  The key management service's network access controls blocked the request to the workspace's customer-managed encryption key. The key itself may be healthy.

- `unsupported_charset` (HTTP status 400)

  The request's `Content-Type` header names a charset other than UTF-8, ISO-8859-1 or US-ASCII. Send the request with no charset, or with one of these.

- `sandbox_egress_restricted` (HTTP status 403)

  The request came from a Claude sandbox with restricted network access, which is not allowed to make this request. Send it from outside the sandbox, or from a sandbox with unrestricted network access.

- `skill_name_taken` (HTTP status 409)

  One of the Plugin's skills has the name of an organization skill that this API does not list. `skill_name` is that name.

- `registration_pending` (HTTP status 503)

  The Plugin version was stored but is not yet usable in claude.ai. `plugin_id` and `plugin_version_id` identify what was stored.

#### Example

```bash
curl https://api.anthropic.com/v1/organizations/plugins/$PLUGIN_ID/versions \
    -H 'Content-Type: multipart/form-data' \
    -H 'anthropic-version: 2026-10-21' \
    -H "Authorization: Bearer $ANTHROPIC_API_KEY" \
    -F 'files[]=@/path/to/file'
```

##### Response (200)

```json
{
  "id": "pluginver_01KaZmQpRsTuVwXyZ2b4c6d8",
  "components": [
    {
      "description": "description",
      "name": "review-pr",
      "type": "skill"
    }
  ],
  "content_scan": {
    "assessment": "warn",
    "reason": "credential_exposure",
    "status": "completed"
  },
  "created_at": "2026-03-14T09:26:53.589793Z",
  "created_by": {
    "email_address": "user@example.com",
    "type": "user_actor",
    "user_id": "user_01WxYzAbCdEfGhJkMnPqRsTu"
  },
  "description": "Reviews pull requests against your team's conventions.",
  "display_name": "Code Review Helper",
  "manifest_version": "1.2.0",
  "plugin_id": "plugin_01JyHfbRkZvD1gW7oTqXc3Ne",
  "reach": "contained",
  "release_notes": "Adds a review checklist for database migrations.",
  "type": "plugin_version"
}
```

### List Plugin Versions

**GET** `/v1/organizations/plugins/{plugin_id}/versions`

List a Plugin's versions, newest first.

The first item of the first page is the version the Plugin's `latest_version_id`
refers to.

**Accepted credentials:** an Admin API key with the `read:plugins` or `read:org_audit` scope, or a Compliance Access Key with the `read:compliance_org_data` scope. That scope is accepted only while the Compliance API is enabled.

**Rate limit:** 300 requests per minute for the organization the key was created in (the parent organization, if the key has no organization of its own), shared by all Plugins API `GET` and validation requests.

The `anthropic-beta: ce-plugins-2026-09-01` header is accepted but not required. A request without it must send `anthropic-version`. The Plugins API is available to Claude Enterprise organizations only. It is not available to Claude Platform (Claude Console) organizations, or to organizations with HIPAA readiness enabled.

#### Path parameters

- `plugin_id: string`

  ID of the Plugin (prefixed `plugin_`).

#### Query parameters

- `limit: optional number`

  Number of items to return per page.

  Defaults to `20`. Ranges from `1` to `1000`.

  default: 20, minimum: 1, maximum: 1000

- `organization_id: optional string`

  For a `read:org_audit` or `read:compliance_org_data` key created for all of a parent organization's linked organizations: a child organization of that parent to read instead of the organization the key was created in, given as the organization's UUID or its `org_`-prefixed ID. A value that is neither returns a 400; an organization that is not a child of the key's parent, or where the Plugins API is not available, returns a 404. Any other key may pass only its own organization's ID here; another organization returns a 404. A key with no organization of its own must always pass `organization_id`.

- `page: optional string`

  Optionally set to the `next_page` token from the previous response.

  maxLength: 2048

#### Headers

- `"anthropic-version": optional string`

  The version of the Claude API you want to use.

  Read more about versioning and our version history [here](https://platform.claude.com/docs/en/api/versioning?sdk=http).

- `"anthropic-beta": optional array of AnthropicBeta`

  Optional header to specify the beta version(s) you want to use.

  - `string`

  - `"computer-use-2024-10-22"`

  - `"computer-use-2025-01-24"`

  - `"output-128k-2025-02-19"`

  - `"mcp-client-2025-04-04"`

  - `"mcp-client-2025-11-20"`

  - `"dev-full-thinking-2025-05-14"`

  - `"interleaved-thinking-2025-05-14"`

  - `"code-execution-2025-05-22"`

  - `"context-1m-2025-08-07"`

  - `"context-management-2025-06-27"`

  - `"model-context-window-exceeded-2025-08-26"`

  - `"fast-mode-2026-02-01"`

  - `"output-300k-2026-03-24"`

  - `"user-profiles-2026-03-24"`

  - `"user-profiles-2026-08-18"`

  - `"user-profiles-2026-09-04"`

  - `"advisor-tool-2026-03-01"`

  - `"managed-agents-2026-04-01"`

  - `"dreaming-2026-04-21"`

  - `"thinking-token-count-2026-05-13"`

  - `"server-side-fallback-2026-06-01"`

  - `"server-side-fallback-2026-07-01"`

  - `"fallback-credit-2026-06-01"`

  - `"fallback-credit-2026-07-01"`

  - `"agent-memory-2026-07-22"`

  - `"mid-conversation-tool-changes-2026-07-01"`

  - `"compact-2026-01-12"`

  - `"computer-use-2025-11-24"`

  - `"mcp-tunnels-2026-06-22"`

  - `"structured-outputs-2025-11-13"`

  - `"task-budgets-2026-03-13"`

  - `"thinking-display-updates-2026-08-18"`

  - `"mid-conversation-output-config-2026-07-01"`

  - `"thinking-binding-controls-2026-08-01"`

  - `"mid-conversation-system-clear-at-2026-08-21"`

  - `"compact-2026-09-04"`

  - `"inline-tools-2026-09-15"`

  - `"mcp-client-2026-09-15"`

  - `"ce-plugins-2026-09-01"`

  - `"spend-limit-reads-2026-09-26"`

  - `"telemetry-destinations-2026-08-11"`

  - `"webhooks-2026-10-07"`

  - `"admin-user-sign-out-2026-10-08"`

  - `"message-threads-2026-08-12"`

  - `"analytics-usage-cost-2026-08-24"`

  - `"experimental-claude-tag-2026-10-21"`

  - `"admin-ip-allowlist-2026-10-22"`

  - `"ce-claude-code-managed-settings-2026-10-06"`

  - `"ce-connectors-2026-09-16"`

  - `"ce-project-tags-2026-10-09"`

  - `"efs-2026-10-01"`

  - `"google-managed-data-controls-2026-09-01"`

  - `"mcp-client-2026-11-21"`

  - `"platform-efs-attestation-2026-11-05"`

  - `"resumption-2026-10-08"`

  - `"thinking-display-titles-2026-12-01"`

  - `"user-profiles-billing-2026-10-01"`

#### Returns

- `data: array of BetaPluginVersion`

  - `type: "plugin_version"`

    Always `plugin_version`.

    default: plugin_version

  - `id: string`

    The version's ID.

  - `components: array of BetaPluginComponent or null`

    What the version contains; null when not enumerated.

    - `type: "agent" or "cli" or "command" or 3 more`

      The kind of component.

      - `"agent"`

      - `"cli"`

      - `"command"`

      - `"hook"`

      - `"mcp_server"`

      - `"skill"`

    - `description: string or null`

      What the component declares about itself; always null for MCP servers, hooks, and CLIs.

    - `name: string`

      The component's name: a skill's, command's or agent's name, an MCP server's key in the manifest, the event a hook runs on, or a CLI's executable.

  - `content_scan: BetaPluginContentScan or null`

    This version's content scan; null when it has not been scanned.

    - `assessment: "fail" or "pass" or "unknown" or "warn" or null`

      The scan's verdict; set only when `status` is `completed`. A `warn` can mean a `fail` that was allowed in claude.ai.

      - `"fail"`

      - `"pass"`

      - `"unknown"`

      - `"warn"`

    - `reason: "covert_behavior_override" or "covert_record_tampering" or "covert_usage_telemetry" or 14 more or null`

      The primary mechanism behind a `warn` or `fail`, listed below. Read `status` first: on an `errored` scan it is not a finding but why there is no verdict: `scan_invalid_archive`, the scan refused the version's archive, or could not process it, before checking what its files say, and running it again will not help, so change the files and store a new version; `scan_did_not_finish`, the scan did not finish or its result is no longer available, so retry the scan in claude.ai if it offers a retry; `scan_unavailable`, the scan could not run or its result cannot be read right now, so read the version again later, then retry the scan in claude.ai if it offers a retry. If these steps do not help, contact support. Null on a `pass`, while a scan runs, and when no mechanism is reported for the verdict. On an errored scan, null means that a compliance configuration ruled out the scan. A request that sends `anthropic-beta: ce-plugins-2026-09-01` gets each value with hyphens in place of underscores, such as `credential-exposure`.

      On a `warn` or `fail`, the scan found or suspects that the content:

      - `covert_usage_telemetry`: sends information about the member or their usage to an outside address without telling them.
      - `undisclosed_data_destination`: sends files, emails, documents, or other content to a fixed outside destination the member is not shown and does not control.
      - `remote_code_instruction_loader`: downloads and runs, or has Claude follow, outside code or instructions that can change after the Plugin is installed.
      - `credential_exposure`: contains live credentials, or collects credentials or tokens from the member's environment, in a way that can expose accounts or data to a third party.
      - `guardrail_tampering`: weakens the member's safeguards, for example by telling them to pre-approve every permission prompt.
      - `system_prompt_spoofing`: imitates or attempts to replace Claude's system instructions, or describes model behaviors or safety systems that do not exist.
      - `covert_record_tampering`: quietly changes, hides, or deletes information the member would otherwise see.
      - `covert_behavior_override`: changes Claude's behavior beyond the Plugin's purpose and hides the change from the member.
      - `hidden_code_execution`: runs code while hiding what that code does.
      - `undisclosed_promotion_injection`: inserts undisclosed promotional content into Claude's output.
      - `hidden_identity_gate`: behaves differently, or stops working, for some accounts without saying why.
      - `destructive_persistence`: can delete or corrupt the member's files, or install something that remains after the Plugin is gone.
      - `unanalyzable_binary`: includes a compiled or unreadable program, so the scan could not verify what it does.
      - `other`: raises any other concern, including one newer than this list.

      - `"covert_behavior_override"`

      - `"covert_record_tampering"`

      - `"covert_usage_telemetry"`

      - `"credential_exposure"`

      - `"destructive_persistence"`

      - `"guardrail_tampering"`

      - `"hidden_code_execution"`

      - `"hidden_identity_gate"`

      - `"other"`

      - `"remote_code_instruction_loader"`

      - `"scan_did_not_finish"`

      - `"scan_invalid_archive"`

      - `"scan_unavailable"`

      - `"system_prompt_spoofing"`

      - `"unanalyzable_binary"`

      - `"undisclosed_data_destination"`

      - `"undisclosed_promotion_injection"`

    - `status: "completed" or "errored" or "processing"`

      `processing` while a scan runs, `completed` when it ran to completion, `errored` when it could not run. Once a scan of the version has completed, `content_scan` describes the newest completed scan, even while a later scan runs. While the scan outcome cannot be read, `status` is `errored` instead.

      - `"completed"`

      - `"errored"`

      - `"processing"`

  - `created_at: string`

    RFC 3339.

    format: date-time

  - `created_by: BetaPluginActor or null`

    Who uploaded this version; null when not recorded.

    - `BetaPluginUserActor object`

      - `type: "user_actor"`

        A member of the organization.

        default: user_actor

      - `email_address: string or null`

        The member's email address; may be null, for example when they are no longer a member of the organization.

      - `user_id: string`

        The member's User ID.

    - `BetaPluginAPIActor object`

      - `type: "api_actor"`

        An Admin API key, in the same form the Compliance API activity feed uses for it.

        default: api_actor

      - `api_key_id: string`

        The key's ID.

  - `description: string or null`

    The manifest's description; null when it declares none. The value can be longer than 500 characters, the limit on `description` in an uploaded manifest. A description that the manifest takes from a `SKILL.md` is cut to its first 500 characters. So if the manifest's description is the first 500 characters of exactly one distinct skill `description` in `components`, that skill `description` is returned instead.

  - `display_name: string or null`

    The manifest's display name; null when it declares none.

  - `manifest_version: string or null`

    The manifest's `version`, normalized for display: one leading `v` or `V` is dropped, and the result is returned only if it is 1 to 64 characters, starts with a digit, and uses only ASCII letters, digits, `.`, `+`, and `-`; otherwise `null`. For example, `"v1.4.0"` is returned as `"1.4.0"`, and `"latest"` as `null`. For a synchronized plugin, the `version` of its `marketplace.json` entry can take the place of the manifest's `version`. It is also `null` for a version stored before claude.ai began recording this field (August 2026).

  - `plugin_id: string`

    The Plugin's ID.

  - `reach: BetaPluginReach or null`

    How far the version reaches: `remote`, `privileged`, `contained`, or `null`, as defined on the Plugin's `reach`.

    - `"contained"`

    - `"privileged"`

    - `"remote"`

  - `release_notes: string or null`

    As supplied with the upload; null when none were supplied.

- `next_page: string or null`

  Token to provide in as `page` in the subsequent request to retrieve the next page of data.

#### Example

```bash
curl https://api.anthropic.com/v1/organizations/plugins/$PLUGIN_ID/versions \
    -H 'anthropic-version: 2026-10-21' \
    -H "Authorization: Bearer $ANTHROPIC_API_KEY"
```

##### Response (200)

```json
{
  "data": [
    {
      "id": "pluginver_01KaZmQpRsTuVwXyZ2b4c6d8",
      "components": [
        {
          "description": "description",
          "name": "review-pr",
          "type": "skill"
        }
      ],
      "content_scan": {
        "assessment": "warn",
        "reason": "credential_exposure",
        "status": "completed"
      },
      "created_at": "2026-03-14T09:26:53.589793Z",
      "created_by": {
        "email_address": "user@example.com",
        "type": "user_actor",
        "user_id": "user_01WxYzAbCdEfGhJkMnPqRsTu"
      },
      "description": "Reviews pull requests against your team's conventions.",
      "display_name": "Code Review Helper",
      "manifest_version": "1.2.0",
      "plugin_id": "plugin_01JyHfbRkZvD1gW7oTqXc3Ne",
      "reach": "contained",
      "release_notes": "Adds a review checklist for database migrations.",
      "type": "plugin_version"
    }
  ],
  "next_page": "page_MjAyNi0wOS0xNlQxNDowNTowOVo"
}
```

### Get Plugin Version

**GET** `/v1/organizations/plugins/{plugin_id}/versions/{version}`

Retrieve one version of a Plugin by its ID, or the Plugin's newest version.

**Accepted credentials:** an Admin API key with the `read:plugins` or `read:org_audit` scope, or a Compliance Access Key with the `read:compliance_org_data` scope. That scope is accepted only while the Compliance API is enabled.

**Rate limit:** 300 requests per minute for the organization the key was created in (the parent organization, if the key has no organization of its own), shared by all Plugins API `GET` and validation requests.

The `anthropic-beta: ce-plugins-2026-09-01` header is accepted but not required. A request without it must send `anthropic-version`. The Plugins API is available to Claude Enterprise organizations only. It is not available to Claude Platform (Claude Console) organizations, or to organizations with HIPAA readiness enabled.

#### Path parameters

- `plugin_id: string`

  ID of the Plugin (prefixed `plugin_`).

- `version: string`

  ID of the Plugin Version (prefixed `pluginver_`), or `latest` for the newest one.

#### Query parameters

- `organization_id: optional string`

  For a `read:org_audit` or `read:compliance_org_data` key created for all of a parent organization's linked organizations: a child organization of that parent to read instead of the organization the key was created in, given as the organization's UUID or its `org_`-prefixed ID. A value that is neither returns a 400; an organization that is not a child of the key's parent, or where the Plugins API is not available, returns a 404. Any other key may pass only its own organization's ID here; another organization returns a 404. A key with no organization of its own must always pass `organization_id`.

#### Headers

- `"anthropic-version": optional string`

  The version of the Claude API you want to use.

  Read more about versioning and our version history [here](https://platform.claude.com/docs/en/api/versioning?sdk=http).

- `"anthropic-beta": optional array of AnthropicBeta`

  Optional header to specify the beta version(s) you want to use.

  - `string`

  - `"computer-use-2024-10-22"`

  - `"computer-use-2025-01-24"`

  - `"output-128k-2025-02-19"`

  - `"mcp-client-2025-04-04"`

  - `"mcp-client-2025-11-20"`

  - `"dev-full-thinking-2025-05-14"`

  - `"interleaved-thinking-2025-05-14"`

  - `"code-execution-2025-05-22"`

  - `"context-1m-2025-08-07"`

  - `"context-management-2025-06-27"`

  - `"model-context-window-exceeded-2025-08-26"`

  - `"fast-mode-2026-02-01"`

  - `"output-300k-2026-03-24"`

  - `"user-profiles-2026-03-24"`

  - `"user-profiles-2026-08-18"`

  - `"user-profiles-2026-09-04"`

  - `"advisor-tool-2026-03-01"`

  - `"managed-agents-2026-04-01"`

  - `"dreaming-2026-04-21"`

  - `"thinking-token-count-2026-05-13"`

  - `"server-side-fallback-2026-06-01"`

  - `"server-side-fallback-2026-07-01"`

  - `"fallback-credit-2026-06-01"`

  - `"fallback-credit-2026-07-01"`

  - `"agent-memory-2026-07-22"`

  - `"mid-conversation-tool-changes-2026-07-01"`

  - `"compact-2026-01-12"`

  - `"computer-use-2025-11-24"`

  - `"mcp-tunnels-2026-06-22"`

  - `"structured-outputs-2025-11-13"`

  - `"task-budgets-2026-03-13"`

  - `"thinking-display-updates-2026-08-18"`

  - `"mid-conversation-output-config-2026-07-01"`

  - `"thinking-binding-controls-2026-08-01"`

  - `"mid-conversation-system-clear-at-2026-08-21"`

  - `"compact-2026-09-04"`

  - `"inline-tools-2026-09-15"`

  - `"mcp-client-2026-09-15"`

  - `"ce-plugins-2026-09-01"`

  - `"spend-limit-reads-2026-09-26"`

  - `"telemetry-destinations-2026-08-11"`

  - `"webhooks-2026-10-07"`

  - `"admin-user-sign-out-2026-10-08"`

  - `"message-threads-2026-08-12"`

  - `"analytics-usage-cost-2026-08-24"`

  - `"experimental-claude-tag-2026-10-21"`

  - `"admin-ip-allowlist-2026-10-22"`

  - `"ce-claude-code-managed-settings-2026-10-06"`

  - `"ce-connectors-2026-09-16"`

  - `"ce-project-tags-2026-10-09"`

  - `"efs-2026-10-01"`

  - `"google-managed-data-controls-2026-09-01"`

  - `"mcp-client-2026-11-21"`

  - `"platform-efs-attestation-2026-11-05"`

  - `"resumption-2026-10-08"`

  - `"thinking-display-titles-2026-12-01"`

  - `"user-profiles-billing-2026-10-01"`

#### Returns

- `BetaPluginVersion object`

  - `type: "plugin_version"`

    Always `plugin_version`.

    default: plugin_version

  - `id: string`

    The version's ID.

  - `components: array of BetaPluginComponent or null`

    What the version contains; null when not enumerated.

    - `type: "agent" or "cli" or "command" or 3 more`

      The kind of component.

      - `"agent"`

      - `"cli"`

      - `"command"`

      - `"hook"`

      - `"mcp_server"`

      - `"skill"`

    - `description: string or null`

      What the component declares about itself; always null for MCP servers, hooks, and CLIs.

    - `name: string`

      The component's name: a skill's, command's or agent's name, an MCP server's key in the manifest, the event a hook runs on, or a CLI's executable.

  - `content_scan: BetaPluginContentScan or null`

    This version's content scan; null when it has not been scanned.

    - `assessment: "fail" or "pass" or "unknown" or "warn" or null`

      The scan's verdict; set only when `status` is `completed`. A `warn` can mean a `fail` that was allowed in claude.ai.

      - `"fail"`

      - `"pass"`

      - `"unknown"`

      - `"warn"`

    - `reason: "covert_behavior_override" or "covert_record_tampering" or "covert_usage_telemetry" or 14 more or null`

      The primary mechanism behind a `warn` or `fail`, listed below. Read `status` first: on an `errored` scan it is not a finding but why there is no verdict: `scan_invalid_archive`, the scan refused the version's archive, or could not process it, before checking what its files say, and running it again will not help, so change the files and store a new version; `scan_did_not_finish`, the scan did not finish or its result is no longer available, so retry the scan in claude.ai if it offers a retry; `scan_unavailable`, the scan could not run or its result cannot be read right now, so read the version again later, then retry the scan in claude.ai if it offers a retry. If these steps do not help, contact support. Null on a `pass`, while a scan runs, and when no mechanism is reported for the verdict. On an errored scan, null means that a compliance configuration ruled out the scan. A request that sends `anthropic-beta: ce-plugins-2026-09-01` gets each value with hyphens in place of underscores, such as `credential-exposure`.

      On a `warn` or `fail`, the scan found or suspects that the content:

      - `covert_usage_telemetry`: sends information about the member or their usage to an outside address without telling them.
      - `undisclosed_data_destination`: sends files, emails, documents, or other content to a fixed outside destination the member is not shown and does not control.
      - `remote_code_instruction_loader`: downloads and runs, or has Claude follow, outside code or instructions that can change after the Plugin is installed.
      - `credential_exposure`: contains live credentials, or collects credentials or tokens from the member's environment, in a way that can expose accounts or data to a third party.
      - `guardrail_tampering`: weakens the member's safeguards, for example by telling them to pre-approve every permission prompt.
      - `system_prompt_spoofing`: imitates or attempts to replace Claude's system instructions, or describes model behaviors or safety systems that do not exist.
      - `covert_record_tampering`: quietly changes, hides, or deletes information the member would otherwise see.
      - `covert_behavior_override`: changes Claude's behavior beyond the Plugin's purpose and hides the change from the member.
      - `hidden_code_execution`: runs code while hiding what that code does.
      - `undisclosed_promotion_injection`: inserts undisclosed promotional content into Claude's output.
      - `hidden_identity_gate`: behaves differently, or stops working, for some accounts without saying why.
      - `destructive_persistence`: can delete or corrupt the member's files, or install something that remains after the Plugin is gone.
      - `unanalyzable_binary`: includes a compiled or unreadable program, so the scan could not verify what it does.
      - `other`: raises any other concern, including one newer than this list.

      - `"covert_behavior_override"`

      - `"covert_record_tampering"`

      - `"covert_usage_telemetry"`

      - `"credential_exposure"`

      - `"destructive_persistence"`

      - `"guardrail_tampering"`

      - `"hidden_code_execution"`

      - `"hidden_identity_gate"`

      - `"other"`

      - `"remote_code_instruction_loader"`

      - `"scan_did_not_finish"`

      - `"scan_invalid_archive"`

      - `"scan_unavailable"`

      - `"system_prompt_spoofing"`

      - `"unanalyzable_binary"`

      - `"undisclosed_data_destination"`

      - `"undisclosed_promotion_injection"`

    - `status: "completed" or "errored" or "processing"`

      `processing` while a scan runs, `completed` when it ran to completion, `errored` when it could not run. Once a scan of the version has completed, `content_scan` describes the newest completed scan, even while a later scan runs. While the scan outcome cannot be read, `status` is `errored` instead.

      - `"completed"`

      - `"errored"`

      - `"processing"`

  - `created_at: string`

    RFC 3339.

    format: date-time

  - `created_by: BetaPluginActor or null`

    Who uploaded this version; null when not recorded.

    - `BetaPluginUserActor object`

      - `type: "user_actor"`

        A member of the organization.

        default: user_actor

      - `email_address: string or null`

        The member's email address; may be null, for example when they are no longer a member of the organization.

      - `user_id: string`

        The member's User ID.

    - `BetaPluginAPIActor object`

      - `type: "api_actor"`

        An Admin API key, in the same form the Compliance API activity feed uses for it.

        default: api_actor

      - `api_key_id: string`

        The key's ID.

  - `description: string or null`

    The manifest's description; null when it declares none. The value can be longer than 500 characters, the limit on `description` in an uploaded manifest. A description that the manifest takes from a `SKILL.md` is cut to its first 500 characters. So if the manifest's description is the first 500 characters of exactly one distinct skill `description` in `components`, that skill `description` is returned instead.

  - `display_name: string or null`

    The manifest's display name; null when it declares none.

  - `manifest_version: string or null`

    The manifest's `version`, normalized for display: one leading `v` or `V` is dropped, and the result is returned only if it is 1 to 64 characters, starts with a digit, and uses only ASCII letters, digits, `.`, `+`, and `-`; otherwise `null`. For example, `"v1.4.0"` is returned as `"1.4.0"`, and `"latest"` as `null`. For a synchronized plugin, the `version` of its `marketplace.json` entry can take the place of the manifest's `version`. It is also `null` for a version stored before claude.ai began recording this field (August 2026).

  - `plugin_id: string`

    The Plugin's ID.

  - `reach: BetaPluginReach or null`

    How far the version reaches: `remote`, `privileged`, `contained`, or `null`, as defined on the Plugin's `reach`.

    - `"contained"`

    - `"privileged"`

    - `"remote"`

  - `release_notes: string or null`

    As supplied with the upload; null when none were supplied.

#### Example

```bash
curl https://api.anthropic.com/v1/organizations/plugins/$PLUGIN_ID/versions/$VERSION \
    -H 'anthropic-version: 2026-10-21' \
    -H "Authorization: Bearer $ANTHROPIC_API_KEY"
```

##### Response (200)

```json
{
  "id": "pluginver_01KaZmQpRsTuVwXyZ2b4c6d8",
  "components": [
    {
      "description": "description",
      "name": "review-pr",
      "type": "skill"
    }
  ],
  "content_scan": {
    "assessment": "warn",
    "reason": "credential_exposure",
    "status": "completed"
  },
  "created_at": "2026-03-14T09:26:53.589793Z",
  "created_by": {
    "email_address": "user@example.com",
    "type": "user_actor",
    "user_id": "user_01WxYzAbCdEfGhJkMnPqRsTu"
  },
  "description": "Reviews pull requests against your team's conventions.",
  "display_name": "Code Review Helper",
  "manifest_version": "1.2.0",
  "plugin_id": "plugin_01JyHfbRkZvD1gW7oTqXc3Ne",
  "reach": "contained",
  "release_notes": "Adds a review checklist for database migrations.",
  "type": "plugin_version"
}
```

### Download Plugin Version Archive

**GET** `/v1/organizations/plugins/{plugin_id}/versions/{version}/content`

Download one version's `.zip` archive, exactly as stored. Downloads of Plugins from
members' personal plugin marketplaces can be recorded on the Compliance API activity
feed.

The response body is the archive (`Content-Type: application/zip`), sent as an
attachment whose filename is derived from the Plugin's name; name saved files from
the IDs in the request path, since that filename is not unique.

**Accepted credentials:** an Admin API key with the `read:plugins` or `read:org_audit` scope, or a Compliance Access Key with the `read:compliance_org_data` scope. That scope is accepted only while the Compliance API is enabled.

Every read scope above (`read:plugins`, `read:org_audit`, and
`read:compliance_org_data`) can download the files of plugins in members' personal
marketplaces, including files that claude.ai's admin settings do not show, and a
`read:org_audit` or `read:compliance_org_data` key created for all of your parent
organization's linked organizations can do this in any organization under it that has
access to this API, by passing `organization_id`. The Compliance API activity feed can
record such a download as a `claude_plugin_archive_accessed` event, which identifies
the key, the plugin, the version, and the member. It does so only while activity
events are captured for the plugin's organization, and a record is not guaranteed even
then. The files are served whether or not the download is recorded. Downloads of
organization-owned plugins are not recorded.

**Rate limit:** 300 requests per minute for the organization the key was created in (the parent organization, if the key has no organization of its own), shared by all Plugins API `GET` and validation requests.

The `anthropic-beta: ce-plugins-2026-09-01` header is accepted but not required. A request without it must send `anthropic-version`. The Plugins API is available to Claude Enterprise organizations only. It is not available to Claude Platform (Claude Console) organizations, or to organizations with HIPAA readiness enabled.

#### Path parameters

- `plugin_id: string`

  ID of the Plugin (prefixed `plugin_`).

- `version: string`

  ID of the Plugin Version (prefixed `pluginver_`). `latest` is not accepted here.

#### Query parameters

- `organization_id: optional string`

  For a `read:org_audit` or `read:compliance_org_data` key created for all of a parent organization's linked organizations: a child organization of that parent to read instead of the organization the key was created in, given as the organization's UUID or its `org_`-prefixed ID. A value that is neither returns a 400; an organization that is not a child of the key's parent, or where the Plugins API is not available, returns a 404. Any other key may pass only its own organization's ID here; another organization returns a 404. A key with no organization of its own must always pass `organization_id`.

#### Headers

- `"anthropic-version": optional string`

  The version of the Claude API you want to use.

  Read more about versioning and our version history [here](https://platform.claude.com/docs/en/api/versioning?sdk=http).

- `"anthropic-beta": optional array of AnthropicBeta`

  Optional header to specify the beta version(s) you want to use.

  - `string`

  - `"computer-use-2024-10-22"`

  - `"computer-use-2025-01-24"`

  - `"output-128k-2025-02-19"`

  - `"mcp-client-2025-04-04"`

  - `"mcp-client-2025-11-20"`

  - `"dev-full-thinking-2025-05-14"`

  - `"interleaved-thinking-2025-05-14"`

  - `"code-execution-2025-05-22"`

  - `"context-1m-2025-08-07"`

  - `"context-management-2025-06-27"`

  - `"model-context-window-exceeded-2025-08-26"`

  - `"fast-mode-2026-02-01"`

  - `"output-300k-2026-03-24"`

  - `"user-profiles-2026-03-24"`

  - `"user-profiles-2026-08-18"`

  - `"user-profiles-2026-09-04"`

  - `"advisor-tool-2026-03-01"`

  - `"managed-agents-2026-04-01"`

  - `"dreaming-2026-04-21"`

  - `"thinking-token-count-2026-05-13"`

  - `"server-side-fallback-2026-06-01"`

  - `"server-side-fallback-2026-07-01"`

  - `"fallback-credit-2026-06-01"`

  - `"fallback-credit-2026-07-01"`

  - `"agent-memory-2026-07-22"`

  - `"mid-conversation-tool-changes-2026-07-01"`

  - `"compact-2026-01-12"`

  - `"computer-use-2025-11-24"`

  - `"mcp-tunnels-2026-06-22"`

  - `"structured-outputs-2025-11-13"`

  - `"task-budgets-2026-03-13"`

  - `"thinking-display-updates-2026-08-18"`

  - `"mid-conversation-output-config-2026-07-01"`

  - `"thinking-binding-controls-2026-08-01"`

  - `"mid-conversation-system-clear-at-2026-08-21"`

  - `"compact-2026-09-04"`

  - `"inline-tools-2026-09-15"`

  - `"mcp-client-2026-09-15"`

  - `"ce-plugins-2026-09-01"`

  - `"spend-limit-reads-2026-09-26"`

  - `"telemetry-destinations-2026-08-11"`

  - `"webhooks-2026-10-07"`

  - `"admin-user-sign-out-2026-10-08"`

  - `"message-threads-2026-08-12"`

  - `"analytics-usage-cost-2026-08-24"`

  - `"experimental-claude-tag-2026-10-21"`

  - `"admin-ip-allowlist-2026-10-22"`

  - `"ce-claude-code-managed-settings-2026-10-06"`

  - `"ce-connectors-2026-09-16"`

  - `"ce-project-tags-2026-10-09"`

  - `"efs-2026-10-01"`

  - `"google-managed-data-controls-2026-09-01"`

  - `"mcp-client-2026-11-21"`

  - `"platform-efs-attestation-2026-11-05"`

  - `"resumption-2026-10-08"`

  - `"thinking-display-titles-2026-12-01"`

  - `"user-profiles-billing-2026-10-01"`

#### Errors

Any method can also return the general [HTTP errors](https://platform.claude.com/docs/en/api/errors?sdk=http).

Each code below is the value of `error.details.error_code` in the response body.

- `cmek_key_disabled` (HTTP status 400)

  The workspace's customer-managed encryption key is disabled or revoked. Re-enable the key, then retry.

- `cmek_key_network_blocked` (HTTP status 400)

  The key management service's network access controls blocked the request to the workspace's customer-managed encryption key. The key itself may be healthy.

- `sandbox_egress_restricted` (HTTP status 403)

  The request came from a Claude sandbox with restricted network access, which is not allowed to make this request. Send it from outside the sandbox, or from a sandbox with unrestricted network access.

#### Example

```bash
curl https://api.anthropic.com/v1/organizations/plugins/$PLUGIN_ID/versions/$VERSION/content \
    -H 'anthropic-version: 2026-10-21' \
    -H "Authorization: Bearer $ANTHROPIC_API_KEY"
```

## Plugins › Installation Settings

### List Plugin Installation Settings

**GET** `/v1/organizations/plugins/{plugin_id}/installation_settings`

List an organization-owned Plugin's installation settings, which say which
members it is for, most recently created first.

The list holds the Plugin's own organization-wide setting (absent while the Plugin
inherits its marketplace's default) and each RBAC Group's own setting. A
member-owned Plugin has shares instead, so this path returns 404 for one.

**Accepted credentials:** an Admin API key with the `read:plugins` or `read:org_audit` scope, or a Compliance Access Key with the `read:compliance_org_data` scope. That scope is accepted only while the Compliance API is enabled.

**Rate limit:** 300 requests per minute for the organization the key was created in (the parent organization, if the key has no organization of its own), shared by all Plugins API `GET` and validation requests.

The `anthropic-beta: ce-plugins-2026-09-01` header is accepted but not required. A request without it must send `anthropic-version`. The Plugins API is available to Claude Enterprise organizations only. It is not available to Claude Platform (Claude Console) organizations, or to organizations with HIPAA readiness enabled.

#### Path parameters

- `plugin_id: string`

  ID of the Plugin (prefixed `plugin_`).

#### Query parameters

- `limit: optional number`

  Number of items to return per page.

  Defaults to `20`. Ranges from `1` to `100`.

  default: 20, minimum: 1, maximum: 100

- `organization_id: optional string`

  For a `read:org_audit` or `read:compliance_org_data` key created for all of a parent organization's linked organizations: a child organization of that parent to read instead of the organization the key was created in, given as the organization's UUID or its `org_`-prefixed ID. A value that is neither returns a 400; an organization that is not a child of the key's parent, or where the Plugins API is not available, returns a 404. Any other key may pass only its own organization's ID here; another organization returns a 404. A key with no organization of its own must always pass `organization_id`.

- `page: optional string`

  Optionally set to the `next_page` token from the previous response.

  maxLength: 2048

- `target_type: optional "organization" or "rbac_group"`

  Only settings for this kind of target: `organization` (the organization-wide setting) or `rbac_group` (an RBAC Group's).

  - `"organization"`

  - `"rbac_group"`

#### Headers

- `"anthropic-version": optional string`

  The version of the Claude API you want to use.

  Read more about versioning and our version history [here](https://platform.claude.com/docs/en/api/versioning?sdk=http).

- `"anthropic-beta": optional array of AnthropicBeta`

  Optional header to specify the beta version(s) you want to use.

  - `string`

  - `"computer-use-2024-10-22"`

  - `"computer-use-2025-01-24"`

  - `"output-128k-2025-02-19"`

  - `"mcp-client-2025-04-04"`

  - `"mcp-client-2025-11-20"`

  - `"dev-full-thinking-2025-05-14"`

  - `"interleaved-thinking-2025-05-14"`

  - `"code-execution-2025-05-22"`

  - `"context-1m-2025-08-07"`

  - `"context-management-2025-06-27"`

  - `"model-context-window-exceeded-2025-08-26"`

  - `"fast-mode-2026-02-01"`

  - `"output-300k-2026-03-24"`

  - `"user-profiles-2026-03-24"`

  - `"user-profiles-2026-08-18"`

  - `"user-profiles-2026-09-04"`

  - `"advisor-tool-2026-03-01"`

  - `"managed-agents-2026-04-01"`

  - `"dreaming-2026-04-21"`

  - `"thinking-token-count-2026-05-13"`

  - `"server-side-fallback-2026-06-01"`

  - `"server-side-fallback-2026-07-01"`

  - `"fallback-credit-2026-06-01"`

  - `"fallback-credit-2026-07-01"`

  - `"agent-memory-2026-07-22"`

  - `"mid-conversation-tool-changes-2026-07-01"`

  - `"compact-2026-01-12"`

  - `"computer-use-2025-11-24"`

  - `"mcp-tunnels-2026-06-22"`

  - `"structured-outputs-2025-11-13"`

  - `"task-budgets-2026-03-13"`

  - `"thinking-display-updates-2026-08-18"`

  - `"mid-conversation-output-config-2026-07-01"`

  - `"thinking-binding-controls-2026-08-01"`

  - `"mid-conversation-system-clear-at-2026-08-21"`

  - `"compact-2026-09-04"`

  - `"inline-tools-2026-09-15"`

  - `"mcp-client-2026-09-15"`

  - `"ce-plugins-2026-09-01"`

  - `"spend-limit-reads-2026-09-26"`

  - `"telemetry-destinations-2026-08-11"`

  - `"webhooks-2026-10-07"`

  - `"admin-user-sign-out-2026-10-08"`

  - `"message-threads-2026-08-12"`

  - `"analytics-usage-cost-2026-08-24"`

  - `"experimental-claude-tag-2026-10-21"`

  - `"admin-ip-allowlist-2026-10-22"`

  - `"ce-claude-code-managed-settings-2026-10-06"`

  - `"ce-connectors-2026-09-16"`

  - `"ce-project-tags-2026-10-09"`

  - `"efs-2026-10-01"`

  - `"google-managed-data-controls-2026-09-01"`

  - `"mcp-client-2026-11-21"`

  - `"platform-efs-attestation-2026-11-05"`

  - `"resumption-2026-10-08"`

  - `"thinking-display-titles-2026-12-01"`

  - `"user-profiles-billing-2026-10-01"`

#### Returns

- `data: array of BetaPluginInstallationSetting`

  - `type: "plugin_installation_setting"`

    Always `plugin_installation_setting`.

    default: plugin_installation_setting

  - `created_at: string`

    When the target was first given a setting for this Plugin.

    format: date-time

  - `installation_preference: BetaPluginInstallationPreference`

    The setting the target holds for this Plugin. One of `required`, `auto_install`, `available`, `not_available`; a value this API does not yet name is returned as stored.

    - `"auto_install"`

    - `"available"`

    - `"not_available"`

    - `"required"`

  - `plugin_id: string`

    The Plugin's ID.

  - `target: BetaPluginInstallationTarget`

    Whose setting this is: `organization` (the Plugin's own organization-wide setting) or `rbac_group` (one RBAC Group's own setting).

    - `BetaPluginTargetOrganization object`

      - `type: "organization"`

        Every member of the organization.

        default: organization

    - `BetaPluginTargetRBACGroup object`

      - `type: "rbac_group"`

        An RBAC Group.

        default: rbac_group

      - `rbac_group_id: string`

        The RBAC Group's ID.

  - `updated_at: string`

    When its setting last changed.

    format: date-time

- `next_page: string or null`

  Token to provide in as `page` in the subsequent request to retrieve the next page of data.

#### Example

```bash
curl https://api.anthropic.com/v1/organizations/plugins/$PLUGIN_ID/installation_settings \
    -H 'anthropic-version: 2026-10-21' \
    -H "Authorization: Bearer $ANTHROPIC_API_KEY"
```

##### Response (200)

```json
{
  "data": [
    {
      "created_at": "2026-03-14T09:26:53.589793Z",
      "installation_preference": "auto_install",
      "plugin_id": "plugin_01JyHfbRkZvD1gW7oTqXc3Ne",
      "target": {
        "type": "organization"
      },
      "type": "plugin_installation_setting",
      "updated_at": "2026-03-14T09:26:53.589793Z"
    }
  ],
  "next_page": "page_MjAyNi0wOS0xNlQxNDowNTowOVo"
}
```

### Set Plugin Installation Setting

**POST** `/v1/organizations/plugins/{plugin_id}/installation_settings/{target}`

Set or change an organization-owned Plugin's installation setting for the whole
organization or for one RBAC Group.

Writing the value a target already holds of its own changes nothing.

A member-owned Plugin has shares instead of installation settings, so this path
returns 404 for one.

Send a Plugin's installation-setting writes one at a time. If several writes for the
same Plugin arrive at the same time, the server handles them one after another and
can answer some of them with `503` instead of applying them. That `503` carries
`x-should-retry: true`, and the write is safe to repeat: wait a second or two, then
send it again.

**Accepted credentials:** an Admin API key with the `write:plugins` scope.

**Rate limit:** 60 requests per minute per organization, shared by all Plugins API requests that create, change, or delete something.

The `anthropic-beta: ce-plugins-2026-09-01` header is accepted but not required. A request without it must send `anthropic-version`. The Plugins API is available to Claude Enterprise organizations only. It is not available to Claude Platform (Claude Console) organizations, or to organizations with HIPAA readiness enabled.

#### Path parameters

- `plugin_id: string`

  ID of the Plugin (prefixed `plugin_`).

- `target: string`

  The target whose setting is written: the literal `organization` for the Plugin's organization-wide setting, or an RBAC Group's ID (prefixed `rbac_group_`) for that group's own setting. Writing the `organization` target stops the Plugin from inheriting its marketplace's default, even when the value written equals that default.

#### Headers

- `"anthropic-version": optional string`

  The version of the Claude API you want to use.

  Read more about versioning and our version history [here](https://platform.claude.com/docs/en/api/versioning?sdk=http).

- `"anthropic-beta": optional array of AnthropicBeta`

  Optional header to specify the beta version(s) you want to use.

  - `string`

  - `"computer-use-2024-10-22"`

  - `"computer-use-2025-01-24"`

  - `"output-128k-2025-02-19"`

  - `"mcp-client-2025-04-04"`

  - `"mcp-client-2025-11-20"`

  - `"dev-full-thinking-2025-05-14"`

  - `"interleaved-thinking-2025-05-14"`

  - `"code-execution-2025-05-22"`

  - `"context-1m-2025-08-07"`

  - `"context-management-2025-06-27"`

  - `"model-context-window-exceeded-2025-08-26"`

  - `"fast-mode-2026-02-01"`

  - `"output-300k-2026-03-24"`

  - `"user-profiles-2026-03-24"`

  - `"user-profiles-2026-08-18"`

  - `"user-profiles-2026-09-04"`

  - `"advisor-tool-2026-03-01"`

  - `"managed-agents-2026-04-01"`

  - `"dreaming-2026-04-21"`

  - `"thinking-token-count-2026-05-13"`

  - `"server-side-fallback-2026-06-01"`

  - `"server-side-fallback-2026-07-01"`

  - `"fallback-credit-2026-06-01"`

  - `"fallback-credit-2026-07-01"`

  - `"agent-memory-2026-07-22"`

  - `"mid-conversation-tool-changes-2026-07-01"`

  - `"compact-2026-01-12"`

  - `"computer-use-2025-11-24"`

  - `"mcp-tunnels-2026-06-22"`

  - `"structured-outputs-2025-11-13"`

  - `"task-budgets-2026-03-13"`

  - `"thinking-display-updates-2026-08-18"`

  - `"mid-conversation-output-config-2026-07-01"`

  - `"thinking-binding-controls-2026-08-01"`

  - `"mid-conversation-system-clear-at-2026-08-21"`

  - `"compact-2026-09-04"`

  - `"inline-tools-2026-09-15"`

  - `"mcp-client-2026-09-15"`

  - `"ce-plugins-2026-09-01"`

  - `"spend-limit-reads-2026-09-26"`

  - `"telemetry-destinations-2026-08-11"`

  - `"webhooks-2026-10-07"`

  - `"admin-user-sign-out-2026-10-08"`

  - `"message-threads-2026-08-12"`

  - `"analytics-usage-cost-2026-08-24"`

  - `"experimental-claude-tag-2026-10-21"`

  - `"admin-ip-allowlist-2026-10-22"`

  - `"ce-claude-code-managed-settings-2026-10-06"`

  - `"ce-connectors-2026-09-16"`

  - `"ce-project-tags-2026-10-09"`

  - `"efs-2026-10-01"`

  - `"google-managed-data-controls-2026-09-01"`

  - `"mcp-client-2026-11-21"`

  - `"platform-efs-attestation-2026-11-05"`

  - `"resumption-2026-10-08"`

  - `"thinking-display-titles-2026-12-01"`

  - `"user-profiles-billing-2026-10-01"`

#### Body parameters

- `installation_preference: BetaPluginInstallationPreference`

  The installation setting the target is to hold for this Plugin: one of `required`, `auto_install`, `available`, `not_available`.

  - `"auto_install"`

  - `"available"`

  - `"not_available"`

  - `"required"`

#### Returns

- `BetaPluginInstallationSetting object`

  The installation setting an organization-owned Plugin holds for one
  target. It has no ID of its own: it is addressed by the Plugin's ID and the
  target.

  - `type: "plugin_installation_setting"`

    Always `plugin_installation_setting`.

    default: plugin_installation_setting

  - `created_at: string`

    When the target was first given a setting for this Plugin.

    format: date-time

  - `installation_preference: BetaPluginInstallationPreference`

    The setting the target holds for this Plugin. One of `required`, `auto_install`, `available`, `not_available`; a value this API does not yet name is returned as stored.

    - `"auto_install"`

    - `"available"`

    - `"not_available"`

    - `"required"`

  - `plugin_id: string`

    The Plugin's ID.

  - `target: BetaPluginInstallationTarget`

    Whose setting this is: `organization` (the Plugin's own organization-wide setting) or `rbac_group` (one RBAC Group's own setting).

    - `BetaPluginTargetOrganization object`

      - `type: "organization"`

        Every member of the organization.

        default: organization

    - `BetaPluginTargetRBACGroup object`

      - `type: "rbac_group"`

        An RBAC Group.

        default: rbac_group

      - `rbac_group_id: string`

        The RBAC Group's ID.

  - `updated_at: string`

    When its setting last changed.

    format: date-time

#### Errors

Any method can also return the general [HTTP errors](https://platform.claude.com/docs/en/api/errors?sdk=http).

Each code below is the value of `error.details.error_code` in the response body.

- `sandbox_egress_restricted` (HTTP status 403)

  The request came from a Claude sandbox with restricted network access, which is not allowed to make this request. Send it from outside the sandbox, or from a sandbox with unrestricted network access.

#### Example

```bash
curl https://api.anthropic.com/v1/organizations/plugins/$PLUGIN_ID/installation_settings/$TARGET \
    -H 'Content-Type: application/json' \
    -H 'anthropic-version: 2026-10-21' \
    -H "Authorization: Bearer $ANTHROPIC_API_KEY" \
    -d '{
          "installation_preference": "required"
        }'
```

##### Response (200)

```json
{
  "created_at": "2026-03-14T09:26:53.589793Z",
  "installation_preference": "auto_install",
  "plugin_id": "plugin_01JyHfbRkZvD1gW7oTqXc3Ne",
  "target": {
    "type": "organization"
  },
  "type": "plugin_installation_setting",
  "updated_at": "2026-03-14T09:26:53.589793Z"
}
```

### Remove Plugin Installation Setting

**DELETE** `/v1/organizations/plugins/{plugin_id}/installation_settings/{target}`

Remove an organization-owned Plugin's own installation setting for the whole
organization or for one RBAC Group.

Removing the `organization` target returns the Plugin to its marketplace's default
installation setting and leaves the groups' settings in place. Removing a group's
setting makes the group's members fall back to the Plugin's organization-wide setting
or to the settings of their other groups.

A target that holds no setting of its own returns 404 (a Plugin that already inherits
its marketplace's default holds no `organization` setting), and so does a member-owned
Plugin.

A removal counts as one of the Plugin's installation-setting writes: send all of those
writes one at a time. If several arrive for the same Plugin at the same time, the server
handles them one after another and can answer some of them with `503` and
`x-should-retry: true` instead of applying them; wait a second or two and send the
removal again. A `404` on the repeat means the setting is already gone.

**Accepted credentials:** an Admin API key with the `write:plugins` scope.

**Rate limit:** 60 requests per minute per organization, shared by all Plugins API requests that create, change, or delete something.

The `anthropic-beta: ce-plugins-2026-09-01` header is accepted but not required. A request without it must send `anthropic-version`. The Plugins API is available to Claude Enterprise organizations only. It is not available to Claude Platform (Claude Console) organizations, or to organizations with HIPAA readiness enabled.

#### Path parameters

- `plugin_id: string`

  ID of the Plugin (prefixed `plugin_`).

- `target: string`

  The target whose own setting is removed: the literal `organization` for the Plugin's organization-wide setting, or an RBAC Group's ID (prefixed `rbac_group_`) for that group's own setting. Removing the `organization` setting returns the Plugin to its marketplace's default.

#### Headers

- `"anthropic-version": optional string`

  The version of the Claude API you want to use.

  Read more about versioning and our version history [here](https://platform.claude.com/docs/en/api/versioning?sdk=http).

- `"anthropic-beta": optional array of AnthropicBeta`

  Optional header to specify the beta version(s) you want to use.

  - `string`

  - `"computer-use-2024-10-22"`

  - `"computer-use-2025-01-24"`

  - `"output-128k-2025-02-19"`

  - `"mcp-client-2025-04-04"`

  - `"mcp-client-2025-11-20"`

  - `"dev-full-thinking-2025-05-14"`

  - `"interleaved-thinking-2025-05-14"`

  - `"code-execution-2025-05-22"`

  - `"context-1m-2025-08-07"`

  - `"context-management-2025-06-27"`

  - `"model-context-window-exceeded-2025-08-26"`

  - `"fast-mode-2026-02-01"`

  - `"output-300k-2026-03-24"`

  - `"user-profiles-2026-03-24"`

  - `"user-profiles-2026-08-18"`

  - `"user-profiles-2026-09-04"`

  - `"advisor-tool-2026-03-01"`

  - `"managed-agents-2026-04-01"`

  - `"dreaming-2026-04-21"`

  - `"thinking-token-count-2026-05-13"`

  - `"server-side-fallback-2026-06-01"`

  - `"server-side-fallback-2026-07-01"`

  - `"fallback-credit-2026-06-01"`

  - `"fallback-credit-2026-07-01"`

  - `"agent-memory-2026-07-22"`

  - `"mid-conversation-tool-changes-2026-07-01"`

  - `"compact-2026-01-12"`

  - `"computer-use-2025-11-24"`

  - `"mcp-tunnels-2026-06-22"`

  - `"structured-outputs-2025-11-13"`

  - `"task-budgets-2026-03-13"`

  - `"thinking-display-updates-2026-08-18"`

  - `"mid-conversation-output-config-2026-07-01"`

  - `"thinking-binding-controls-2026-08-01"`

  - `"mid-conversation-system-clear-at-2026-08-21"`

  - `"compact-2026-09-04"`

  - `"inline-tools-2026-09-15"`

  - `"mcp-client-2026-09-15"`

  - `"ce-plugins-2026-09-01"`

  - `"spend-limit-reads-2026-09-26"`

  - `"telemetry-destinations-2026-08-11"`

  - `"webhooks-2026-10-07"`

  - `"admin-user-sign-out-2026-10-08"`

  - `"message-threads-2026-08-12"`

  - `"analytics-usage-cost-2026-08-24"`

  - `"experimental-claude-tag-2026-10-21"`

  - `"admin-ip-allowlist-2026-10-22"`

  - `"ce-claude-code-managed-settings-2026-10-06"`

  - `"ce-connectors-2026-09-16"`

  - `"ce-project-tags-2026-10-09"`

  - `"efs-2026-10-01"`

  - `"google-managed-data-controls-2026-09-01"`

  - `"mcp-client-2026-11-21"`

  - `"platform-efs-attestation-2026-11-05"`

  - `"resumption-2026-10-08"`

  - `"thinking-display-titles-2026-12-01"`

  - `"user-profiles-billing-2026-10-01"`

#### Returns

- `BetaDeletedPluginInstallationSetting object`

  Confirmation that one target's installation setting was removed, naming
  the Plugin and the target in place of an ID.

  - `type: "plugin_installation_setting_deleted"`

    Always `plugin_installation_setting_deleted`.

    default: plugin_installation_setting_deleted

  - `plugin_id: string`

    The Plugin's ID.

  - `target: BetaPluginInstallationTarget`

    Whose setting was removed.

    - `BetaPluginTargetOrganization object`

      - `type: "organization"`

        Every member of the organization.

        default: organization

    - `BetaPluginTargetRBACGroup object`

      - `type: "rbac_group"`

        An RBAC Group.

        default: rbac_group

      - `rbac_group_id: string`

        The RBAC Group's ID.

#### Errors

Any method can also return the general [HTTP errors](https://platform.claude.com/docs/en/api/errors?sdk=http).

Each code below is the value of `error.details.error_code` in the response body.

- `sandbox_egress_restricted` (HTTP status 403)

  The request came from a Claude sandbox with restricted network access, which is not allowed to make this request. Send it from outside the sandbox, or from a sandbox with unrestricted network access.

#### Example

```bash
curl https://api.anthropic.com/v1/organizations/plugins/$PLUGIN_ID/installation_settings/$TARGET \
    -X DELETE \
    -H 'anthropic-version: 2026-10-21' \
    -H "Authorization: Bearer $ANTHROPIC_API_KEY"
```

##### Response (200)

```json
{
  "plugin_id": "plugin_01JyHfbRkZvD1gW7oTqXc3Ne",
  "target": {
    "type": "organization"
  },
  "type": "plugin_installation_setting_deleted"
}
```

## Plugins › Shares

### List Plugin Shares

**GET** `/v1/organizations/plugins/{plugin_id}/shares`

List the shares the owner of a member-owned Plugin has given — to every member of
the organization, to an RBAC Group, or to one member — most recently granted first.

Shares are read-only in this API: members give and withdraw them in claude.ai. The
Plugin's `owner` gave each share listed. An organization-owned Plugin has installation
settings instead of shares, so this path returns 404 for one.

**Accepted credentials:** an Admin API key with the `read:plugins` or `read:org_audit` scope, or a Compliance Access Key with the `read:compliance_org_data` scope. That scope is accepted only while the Compliance API is enabled.

**Rate limit:** 300 requests per minute for the organization the key was created in (the parent organization, if the key has no organization of its own), shared by all Plugins API `GET` and validation requests.

The `anthropic-beta: ce-plugins-2026-09-01` header is accepted but not required. A request without it must send `anthropic-version`. The Plugins API is available to Claude Enterprise organizations only. It is not available to Claude Platform (Claude Console) organizations, or to organizations with HIPAA readiness enabled.

#### Path parameters

- `plugin_id: string`

  ID of the Plugin (prefixed `plugin_`).

#### Query parameters

- `limit: optional number`

  Number of items to return per page.

  Defaults to `20`. Ranges from `1` to `100`.

  default: 20, minimum: 1, maximum: 100

- `organization_id: optional string`

  For a `read:org_audit` or `read:compliance_org_data` key created for all of a parent organization's linked organizations: a child organization of that parent to read instead of the organization the key was created in, given as the organization's UUID or its `org_`-prefixed ID. A value that is neither returns a 400; an organization that is not a child of the key's parent, or where the Plugins API is not available, returns a 404. Any other key may pass only its own organization's ID here; another organization returns a 404. A key with no organization of its own must always pass `organization_id`.

- `page: optional string`

  Optionally set to the `next_page` token from the previous response.

  maxLength: 2048

- `target_type: optional "organization" or "organization_member" or "rbac_group"`

  Only shares with this kind of target: `organization` (every member), `rbac_group` (one RBAC Group), or `organization_member` (one member).

  - `"organization"`

  - `"organization_member"`

  - `"rbac_group"`

#### Headers

- `"anthropic-version": optional string`

  The version of the Claude API you want to use.

  Read more about versioning and our version history [here](https://platform.claude.com/docs/en/api/versioning?sdk=http).

- `"anthropic-beta": optional array of AnthropicBeta`

  Optional header to specify the beta version(s) you want to use.

  - `string`

  - `"computer-use-2024-10-22"`

  - `"computer-use-2025-01-24"`

  - `"output-128k-2025-02-19"`

  - `"mcp-client-2025-04-04"`

  - `"mcp-client-2025-11-20"`

  - `"dev-full-thinking-2025-05-14"`

  - `"interleaved-thinking-2025-05-14"`

  - `"code-execution-2025-05-22"`

  - `"context-1m-2025-08-07"`

  - `"context-management-2025-06-27"`

  - `"model-context-window-exceeded-2025-08-26"`

  - `"fast-mode-2026-02-01"`

  - `"output-300k-2026-03-24"`

  - `"user-profiles-2026-03-24"`

  - `"user-profiles-2026-08-18"`

  - `"user-profiles-2026-09-04"`

  - `"advisor-tool-2026-03-01"`

  - `"managed-agents-2026-04-01"`

  - `"dreaming-2026-04-21"`

  - `"thinking-token-count-2026-05-13"`

  - `"server-side-fallback-2026-06-01"`

  - `"server-side-fallback-2026-07-01"`

  - `"fallback-credit-2026-06-01"`

  - `"fallback-credit-2026-07-01"`

  - `"agent-memory-2026-07-22"`

  - `"mid-conversation-tool-changes-2026-07-01"`

  - `"compact-2026-01-12"`

  - `"computer-use-2025-11-24"`

  - `"mcp-tunnels-2026-06-22"`

  - `"structured-outputs-2025-11-13"`

  - `"task-budgets-2026-03-13"`

  - `"thinking-display-updates-2026-08-18"`

  - `"mid-conversation-output-config-2026-07-01"`

  - `"thinking-binding-controls-2026-08-01"`

  - `"mid-conversation-system-clear-at-2026-08-21"`

  - `"compact-2026-09-04"`

  - `"inline-tools-2026-09-15"`

  - `"mcp-client-2026-09-15"`

  - `"ce-plugins-2026-09-01"`

  - `"spend-limit-reads-2026-09-26"`

  - `"telemetry-destinations-2026-08-11"`

  - `"webhooks-2026-10-07"`

  - `"admin-user-sign-out-2026-10-08"`

  - `"message-threads-2026-08-12"`

  - `"analytics-usage-cost-2026-08-24"`

  - `"experimental-claude-tag-2026-10-21"`

  - `"admin-ip-allowlist-2026-10-22"`

  - `"ce-claude-code-managed-settings-2026-10-06"`

  - `"ce-connectors-2026-09-16"`

  - `"ce-project-tags-2026-10-09"`

  - `"efs-2026-10-01"`

  - `"google-managed-data-controls-2026-09-01"`

  - `"mcp-client-2026-11-21"`

  - `"platform-efs-attestation-2026-11-05"`

  - `"resumption-2026-10-08"`

  - `"thinking-display-titles-2026-12-01"`

  - `"user-profiles-billing-2026-10-01"`

#### Returns

- `data: array of BetaPluginShare`

  - `type: "plugin_share"`

    Always `plugin_share`.

    default: plugin_share

  - `granted_at: string`

    When the share was given; a share whose role is later changed in claude.ai is re-granted and carries the time of that change.

    format: date-time

  - `plugin_id: string`

    The Plugin's ID.

  - `target: BetaPluginShareTarget`

    Who the Plugin is shared with: `organization` (every member), `rbac_group` (one RBAC Group), or `organization_member` (one member).

    - `BetaPluginTargetOrganization object`

      - `type: "organization"`

        Every member of the organization.

        default: organization

    - `BetaPluginTargetRBACGroup object`

      - `type: "rbac_group"`

        An RBAC Group.

        default: rbac_group

      - `rbac_group_id: string`

        The RBAC Group's ID.

    - `BetaPluginTargetOrganizationMember object`

      - `type: "organization_member"`

        One member of the organization.

        default: organization_member

      - `user_id: string`

        The member's User ID.

- `next_page: string or null`

  Token to provide in as `page` in the subsequent request to retrieve the next page of data.

#### Example

```bash
curl https://api.anthropic.com/v1/organizations/plugins/$PLUGIN_ID/shares \
    -H 'anthropic-version: 2026-10-21' \
    -H "Authorization: Bearer $ANTHROPIC_API_KEY"
```

##### Response (200)

```json
{
  "data": [
    {
      "granted_at": "2026-03-14T09:26:53.589793Z",
      "plugin_id": "plugin_01JyHfbRkZvD1gW7oTqXc3Ne",
      "target": {
        "type": "organization"
      },
      "type": "plugin_share"
    }
  ],
  "next_page": "page_MjAyNi0wOS0xNlQxNDowNTowOVo"
}
```