---
title: Plugins
url: https://platform.claude.com/docs/en/api/beta/organization/claude_tag/bundles/plugins
---

# Plugins

## Get Bundle Plugins

**GET** `/v1/organizations/claude_tag/bundles/{bundle_id}/plugins`

Get the identifiers of the Plugins a Bundle holds.

### Path parameters

- `bundle_id: string`

  The Bundle's identifier, starting with `capp_`.

### Headers

- `"anthropic-version": optional string`

  The version of the Claude API you want to use.

  Read more about versioning and our version history [here](https://platform.claude.com/docs/en/api/versioning?sdk=http).

- `"anthropic-beta": optional array of AnthropicBeta`

  This endpoint is in beta: requests must send `experimental-claude-tag-2026-10-21` in this header.

  - `string`

  - `"computer-use-2024-10-22"`

  - `"computer-use-2025-01-24"`

  - `"output-128k-2025-02-19"`

  - `"mcp-client-2025-04-04"`

  - `"mcp-client-2025-11-20"`

  - `"dev-full-thinking-2025-05-14"`

  - `"interleaved-thinking-2025-05-14"`

  - `"code-execution-2025-05-22"`

  - `"context-1m-2025-08-07"`

  - `"context-management-2025-06-27"`

  - `"model-context-window-exceeded-2025-08-26"`

  - `"fast-mode-2026-02-01"`

  - `"output-300k-2026-03-24"`

  - `"user-profiles-2026-03-24"`

  - `"user-profiles-2026-08-18"`

  - `"user-profiles-2026-09-04"`

  - `"advisor-tool-2026-03-01"`

  - `"managed-agents-2026-04-01"`

  - `"dreaming-2026-04-21"`

  - `"thinking-token-count-2026-05-13"`

  - `"server-side-fallback-2026-06-01"`

  - `"server-side-fallback-2026-07-01"`

  - `"fallback-credit-2026-06-01"`

  - `"fallback-credit-2026-07-01"`

  - `"agent-memory-2026-07-22"`

  - `"mid-conversation-tool-changes-2026-07-01"`

  - `"compact-2026-01-12"`

  - `"computer-use-2025-11-24"`

  - `"mcp-tunnels-2026-06-22"`

  - `"structured-outputs-2025-11-13"`

  - `"task-budgets-2026-03-13"`

  - `"thinking-display-updates-2026-08-18"`

  - `"mid-conversation-output-config-2026-07-01"`

  - `"thinking-binding-controls-2026-08-01"`

  - `"mid-conversation-system-clear-at-2026-08-21"`

  - `"compact-2026-09-04"`

  - `"inline-tools-2026-09-15"`

  - `"mcp-client-2026-09-15"`

  - `"ce-plugins-2026-09-01"`

  - `"spend-limit-reads-2026-09-26"`

  - `"telemetry-destinations-2026-08-11"`

  - `"webhooks-2026-10-07"`

  - `"admin-user-sign-out-2026-10-08"`

  - `"message-threads-2026-08-12"`

  - `"analytics-usage-cost-2026-08-24"`

  - `"experimental-claude-tag-2026-10-21"`

  - `"admin-ip-allowlist-2026-10-22"`

  - `"ce-claude-code-managed-settings-2026-10-06"`

  - `"ce-connectors-2026-09-16"`

  - `"ce-project-tags-2026-10-09"`

  - `"efs-2026-10-01"`

  - `"google-managed-data-controls-2026-09-01"`

  - `"mcp-client-2026-11-21"`

  - `"platform-efs-attestation-2026-11-05"`

  - `"resumption-2026-10-08"`

  - `"thinking-display-titles-2026-12-01"`

  - `"user-profiles-billing-2026-10-01"`

### Returns

- `BetaClaudeTagBundlePlugins object`

  The Plugins a Bundle holds, which load in the sessions that can use the Bundle.

  - `type: "bundle_plugins"`

  - `bundle_id: string`

    The Bundle's identifier. Starts with `capp_`.

  - `plugin_ids: array of string`

    The Plugins' identifiers, in the order the Bundle holds them. Each starts with `plugin_`, except that an entry added in claude.ai can have another form. Empty when it holds none.

### Errors

Any method can also return the general [HTTP errors](https://platform.claude.com/docs/en/api/errors?sdk=http).

Each code below is the value of `error.details.error_code` in the response body.

- `api_key_scope_missing` (HTTP status 403)

  The API key lacks the scope the request needs: `read:claude_tag` for a read, `write:claude_tag` for a change.

- `claude_tag_writes_not_enabled` (HTTP status 403)

  Changes through the Claude Tag API are not enabled for the organization.

- `compliance_configuration_restricted` (HTTP status 403)

  The organization's compliance configuration does not let Claude Tag store anything new.

- `organization_level_scoped_api_key_required` (HTTP status 403)

  The credential is not a scoped API key that is bound at the organization level.

### Example

```bash
curl https://api.anthropic.com/v1/organizations/claude_tag/bundles/$BUNDLE_ID/plugins \
    -H 'anthropic-version: 2026-10-21' \
    -H 'anthropic-beta: experimental-claude-tag-2026-10-21' \
    -H "Authorization: Bearer $ANTHROPIC_API_KEY"
```

#### Response (200)

```json
{
  "bundle_id": "capp_011CZkZjLP1cWxj5EtMmdgbq",
  "plugin_ids": [
    "plugin_01JyHfbRkZvD1gW7oTqXc3Ne"
  ],
  "type": "bundle_plugins"
}
```

## Update Bundle Plugins

**POST** `/v1/organizations/claude_tag/bundles/{bundle_id}/plugins`

Replace the Plugins a Bundle holds. `plugin_ids` replaces the whole list, null or an empty list clears it, and leaving it out changes nothing. Each Plugin the update adds must be available to the organization; one the Bundle already holds can always be kept. The later of two updates wins. Some Bundles are managed in claude.ai, and an update of one returns 400.

### Path parameters

- `bundle_id: string`

  The Bundle's identifier, starting with `capp_`.

### Headers

- `"anthropic-version": optional string`

  The version of the Claude API you want to use.

  Read more about versioning and our version history [here](https://platform.claude.com/docs/en/api/versioning?sdk=http).

- `"anthropic-beta": optional array of AnthropicBeta`

  This endpoint is in beta: requests must send `experimental-claude-tag-2026-10-21` in this header.

  - `string`

  - `"computer-use-2024-10-22"`

  - `"computer-use-2025-01-24"`

  - `"output-128k-2025-02-19"`

  - `"mcp-client-2025-04-04"`

  - `"mcp-client-2025-11-20"`

  - `"dev-full-thinking-2025-05-14"`

  - `"interleaved-thinking-2025-05-14"`

  - `"code-execution-2025-05-22"`

  - `"context-1m-2025-08-07"`

  - `"context-management-2025-06-27"`

  - `"model-context-window-exceeded-2025-08-26"`

  - `"fast-mode-2026-02-01"`

  - `"output-300k-2026-03-24"`

  - `"user-profiles-2026-03-24"`

  - `"user-profiles-2026-08-18"`

  - `"user-profiles-2026-09-04"`

  - `"advisor-tool-2026-03-01"`

  - `"managed-agents-2026-04-01"`

  - `"dreaming-2026-04-21"`

  - `"thinking-token-count-2026-05-13"`

  - `"server-side-fallback-2026-06-01"`

  - `"server-side-fallback-2026-07-01"`

  - `"fallback-credit-2026-06-01"`

  - `"fallback-credit-2026-07-01"`

  - `"agent-memory-2026-07-22"`

  - `"mid-conversation-tool-changes-2026-07-01"`

  - `"compact-2026-01-12"`

  - `"computer-use-2025-11-24"`

  - `"mcp-tunnels-2026-06-22"`

  - `"structured-outputs-2025-11-13"`

  - `"task-budgets-2026-03-13"`

  - `"thinking-display-updates-2026-08-18"`

  - `"mid-conversation-output-config-2026-07-01"`

  - `"thinking-binding-controls-2026-08-01"`

  - `"mid-conversation-system-clear-at-2026-08-21"`

  - `"compact-2026-09-04"`

  - `"inline-tools-2026-09-15"`

  - `"mcp-client-2026-09-15"`

  - `"ce-plugins-2026-09-01"`

  - `"spend-limit-reads-2026-09-26"`

  - `"telemetry-destinations-2026-08-11"`

  - `"webhooks-2026-10-07"`

  - `"admin-user-sign-out-2026-10-08"`

  - `"message-threads-2026-08-12"`

  - `"analytics-usage-cost-2026-08-24"`

  - `"experimental-claude-tag-2026-10-21"`

  - `"admin-ip-allowlist-2026-10-22"`

  - `"ce-claude-code-managed-settings-2026-10-06"`

  - `"ce-connectors-2026-09-16"`

  - `"ce-project-tags-2026-10-09"`

  - `"efs-2026-10-01"`

  - `"google-managed-data-controls-2026-09-01"`

  - `"mcp-client-2026-11-21"`

  - `"platform-efs-attestation-2026-11-05"`

  - `"resumption-2026-10-08"`

  - `"thinking-display-titles-2026-12-01"`

  - `"user-profiles-billing-2026-10-01"`

### Body parameters

- `plugin_ids: optional array of string or null`

  The Plugins the Bundle is to hold, which replace the whole list. Each one the update adds is an identifier starting with `plugin_`, and entries the Bundle already holds can be sent back as they are. At most 200 distinct entries when the update adds one. Null or an empty list clears it.

### Returns

- `BetaClaudeTagBundlePlugins object`

  The Plugins a Bundle holds, which load in the sessions that can use the Bundle.

  - `type: "bundle_plugins"`

  - `bundle_id: string`

    The Bundle's identifier. Starts with `capp_`.

  - `plugin_ids: array of string`

    The Plugins' identifiers, in the order the Bundle holds them. Each starts with `plugin_`, except that an entry added in claude.ai can have another form. Empty when it holds none.

### Errors

Any method can also return the general [HTTP errors](https://platform.claude.com/docs/en/api/errors?sdk=http).

Each code below is the value of `error.details.error_code` in the response body.

- `bundle_attachment_not_supported` (HTTP status 400)

  The Bundle has an attachment this API does not support editing, so the Bundle can be changed only in claude.ai.

- `bundle_on_call` (HTTP status 400)

  This Bundle is managed in claude.ai and can't be changed through the API.

- `cmek_not_ruled_out` (HTTP status 400)

  The request is not supported for an organization that may use customer-managed encryption keys.

- `cmek_operation_unsupported` (HTTP status 400)

  The request is not supported for an organization that uses customer-managed encryption keys.

- `plugin_limit_exceeded` (HTTP status 400)

  The update adds an entry, and the list would hold more distinct entries than the limit.

- `plugin_not_available` (HTTP status 400)

  The update adds a Plugin that is not available to the organization.

- `api_key_scope_missing` (HTTP status 403)

  The API key lacks the scope the request needs: `read:claude_tag` for a read, `write:claude_tag` for a change.

- `claude_tag_writes_not_enabled` (HTTP status 403)

  Changes through the Claude Tag API are not enabled for the organization.

- `compliance_configuration_restricted` (HTTP status 403)

  The organization's compliance configuration does not let Claude Tag store anything new.

- `organization_level_scoped_api_key_required` (HTTP status 403)

  The credential is not a scoped API key that is bound at the organization level.

- `remote_sessions_not_enabled` (HTTP status 403)

  Remote sessions are not enabled for the organization.

- `slack_channel_set_up_settings_conflict` (HTTP status 409)

  The request set the channel up, and something else then changed the channel or removed it. Nothing of `settings` was stored.

### Example

```bash
curl https://api.anthropic.com/v1/organizations/claude_tag/bundles/$BUNDLE_ID/plugins \
    -H 'Content-Type: application/json' \
    -H 'anthropic-version: 2026-10-21' \
    -H 'anthropic-beta: experimental-claude-tag-2026-10-21' \
    -H "Authorization: Bearer $ANTHROPIC_API_KEY" \
    -d '{
          "plugin_ids": [
            "plugin_01JyHfbRkZvD1gW7oTqXc3Ne"
          ]
        }'
```

#### Response (200)

```json
{
  "bundle_id": "capp_011CZkZjLP1cWxj5EtMmdgbq",
  "plugin_ids": [
    "plugin_01JyHfbRkZvD1gW7oTqXc3Ne"
  ],
  "type": "bundle_plugins"
}
```

## Domain types

### Beta Claude Tag Bundle Plugins

- `BetaClaudeTagBundlePlugins object`

  The Plugins a Bundle holds, which load in the sessions that can use the Bundle.

  - `type: "bundle_plugins"`

  - `bundle_id: string`

    The Bundle's identifier. Starts with `capp_`.

  - `plugin_ids: array of string`

    The Plugins' identifiers, in the order the Bundle holds them. Each starts with `plugin_`, except that an entry added in claude.ai can have another form. Empty when it holds none.