---
title: Poll for Work
url: https://platform.claude.com/docs/en/api/beta/environments/work/poll
---

# Poll for Work

**GET** `/v1/environments/{environment_id}/work/poll`

Note: these endpoints are called automatically by the pre-built environment worker provided in the SDKs and CLI, for orchestrating sessions with self-hosted sandbox environments. They are included here as a reference; you do not need to invoke them directly.

Long poll for work items in the queue.

## Path parameters

- `environment_id: string`

## Query parameters

- `block_ms: optional number`

  How long to wait for work to arrive before returning. Must be 1-999 in milliseconds. Defaults to non-blocking (returns immediately if no work is available).

  minimum: 1

- `reclaim_older_than_ms: optional number`

  Reclaim unacknowledged work items older than this many milliseconds. If omitted, uses the default (5000ms).

  minimum: 1

## Headers

- `"anthropic-version": optional string`

  The version of the Claude API you want to use.

  Read more about versioning and our version history [here](https://platform.claude.com/docs/en/api/versioning?sdk=http).

- `"anthropic-beta": optional array of AnthropicBeta`

  Optional header to specify the beta version(s) you want to use.

  - `string`

  - `"computer-use-2024-10-22"`

  - `"computer-use-2025-01-24"`

  - `"output-128k-2025-02-19"`

  - `"mcp-client-2025-04-04"`

  - `"mcp-client-2025-11-20"`

  - `"dev-full-thinking-2025-05-14"`

  - `"interleaved-thinking-2025-05-14"`

  - `"code-execution-2025-05-22"`

  - `"context-1m-2025-08-07"`

  - `"context-management-2025-06-27"`

  - `"model-context-window-exceeded-2025-08-26"`

  - `"fast-mode-2026-02-01"`

  - `"output-300k-2026-03-24"`

  - `"user-profiles-2026-03-24"`

  - `"user-profiles-2026-08-18"`

  - `"user-profiles-2026-09-04"`

  - `"advisor-tool-2026-03-01"`

  - `"managed-agents-2026-04-01"`

  - `"dreaming-2026-04-21"`

  - `"thinking-token-count-2026-05-13"`

  - `"server-side-fallback-2026-06-01"`

  - `"server-side-fallback-2026-07-01"`

  - `"fallback-credit-2026-06-01"`

  - `"fallback-credit-2026-07-01"`

  - `"agent-memory-2026-07-22"`

  - `"mid-conversation-tool-changes-2026-07-01"`

  - `"compact-2026-01-12"`

  - `"computer-use-2025-11-24"`

  - `"mcp-tunnels-2026-06-22"`

  - `"structured-outputs-2025-11-13"`

  - `"task-budgets-2026-03-13"`

  - `"thinking-display-updates-2026-08-18"`

  - `"mid-conversation-output-config-2026-07-01"`

  - `"thinking-binding-controls-2026-08-01"`

  - `"mid-conversation-system-clear-at-2026-08-21"`

  - `"compact-2026-09-04"`

  - `"inline-tools-2026-09-15"`

  - `"mcp-client-2026-09-15"`

  - `"ce-plugins-2026-09-01"`

  - `"spend-limit-reads-2026-09-26"`

  - `"telemetry-destinations-2026-08-11"`

  - `"webhooks-2026-10-07"`

  - `"admin-user-sign-out-2026-10-08"`

  - `"message-threads-2026-08-12"`

  - `"analytics-usage-cost-2026-08-24"`

  - `"experimental-claude-tag-2026-10-21"`

  - `"admin-ip-allowlist-2026-10-22"`

  - `"ce-claude-code-managed-settings-2026-10-06"`

  - `"ce-connectors-2026-09-16"`

  - `"ce-project-tags-2026-10-09"`

  - `"efs-2026-10-01"`

  - `"google-managed-data-controls-2026-09-01"`

  - `"mcp-client-2026-11-21"`

  - `"platform-efs-attestation-2026-11-05"`

  - `"resumption-2026-10-08"`

  - `"thinking-display-titles-2026-12-01"`

  - `"user-profiles-billing-2026-10-01"`

- `"Anthropic-Worker-ID": optional string`

  Unique identifier for the specific worker polling, used to track aggregated environment-level work metrics in Console

## Returns

- `BetaSelfHostedWork object`

  Work resource representing a unit of work in a self-hosted environment.

  Work items are queued when sessions are created or when long-dormant sessions
  receive new messages. The environment worker polls for work to execute in a
  self-hosted sandbox.

  - `type: "work"`

    The type of object (always 'work')

    default: work

  - `id: string`

    Work identifier (e.g., 'work_...')

  - `acknowledged_at: string or null`

    RFC 3339 timestamp when the work item was acknowledged and assigned to a self-hosted sandbox

  - `created_at: string`

    RFC 3339 timestamp when work was created

  - `data: BetaSessionWorkData`

    The actual work to be performed

    - `type: "session"`

      Type of work data

    - `id: string`

      Session identifier (e.g., 'session_...')

  - `environment_id: string`

    Environment identifier this work belongs to (e.g., `env_...`)

  - `latest_heartbeat_at: string or null`

    RFC 3339 timestamp of the most recent heartbeat

  - `metadata: map[string]`

    User-provided metadata key-value pairs associated with this work item

  - `secret: string or null`

    Credential payload used by the environment worker to execute this work item. May be populated when polling for work; null on all other retrieval paths.

  - `started_at: string or null`

    RFC 3339 timestamp when work execution started

  - `state: "queued" or "starting" or "active" or 2 more`

    Current state of the work item

    - `"queued"`

    - `"starting"`

    - `"active"`

    - `"stopping"`

    - `"stopped"`

  - `stop_requested_at: string or null`

    RFC 3339 timestamp when stop was requested

  - `stopped_at: string or null`

    RFC 3339 timestamp when work execution stopped

## Example

```bash
curl https://api.anthropic.com/v1/environments/$ENVIRONMENT_ID/work/poll \
    -H 'anthropic-version: 2026-10-21' \
    -H 'anthropic-beta: managed-agents-2026-04-01' \
    -H "Authorization: Bearer $ANTHROPIC_API_KEY"
```

### Response (200)

```json
{
  "id": "id",
  "acknowledged_at": "acknowledged_at",
  "created_at": "created_at",
  "data": {
    "id": "id",
    "type": "session"
  },
  "environment_id": "environment_id",
  "latest_heartbeat_at": "latest_heartbeat_at",
  "metadata": {
    "foo": "string"
  },
  "secret": "secret",
  "started_at": "started_at",
  "state": "queued",
  "stop_requested_at": "stop_requested_at",
  "stopped_at": "stopped_at",
  "type": "work"
}
```

## Example (Claude Platform on AWS)

```bash
curl https://aws-external-anthropic.$AWS_REGION.api.aws/v1/environments/$ENVIRONMENT_ID/work/poll \
    -H 'anthropic-version: 2026-10-21' \
    -H 'anthropic-beta: managed-agents-2026-04-01' \
    --aws-sigv4 "aws:amz:$AWS_REGION:aws-external-anthropic" \
    --user "$AWS_ACCESS_KEY_ID:$AWS_SECRET_ACCESS_KEY" \
    -H "x-amz-security-token: $AWS_SESSION_TOKEN" \
    -H "anthropic-workspace-id: $ANTHROPIC_AWS_WORKSPACE_ID"
```

## Example (Google Cloud, Anthropic managed)

```bash
curl https://claude.googleapis.com/v1/projects/$ANTHROPIC_GOOGLE_CLOUD_PROJECT/locations/global/workspaces/$ANTHROPIC_GOOGLE_CLOUD_WORKSPACE_ID/invoke/v1/environments/$ENVIRONMENT_ID/work/poll \
    -H 'anthropic-version: 2026-10-21' \
    -H 'anthropic-beta: managed-agents-2026-04-01' \
    -H "Authorization: Bearer $(gcloud auth application-default print-access-token)"
```