---
title: Project Tag Keys
url: https://platform.claude.com/docs/en/api/beta/organization/apps/project_tag_keys
---

# Project Tag Keys

## List Project Tag Keys

**GET** `/v1/organizations/apps/project_tag_keys`

List the organization's tag keys, newest first.

**Accepted credentials:** an organization-level Admin API key with the `read:project_tags` scope.

Every request must include the beta header `anthropic-beta: ce-project-tags-2026-10-09`. The SDKs and the `ant` CLI send it for you. A request without it, or from an organization that doesn't have access to project tags, returns `404`. The Admin API for project tags is in beta for eligible Claude Enterprise organizations. See [Before you begin](https://platform.claude.com/docs/en/manage-claude/project-tags?sdk=http#before-you-begin).

### Query parameters

- `include_archived: optional boolean`

  Whether to include archived tag keys. Defaults to `false`.

  default: false

- `limit: optional number`

  Number of items to return per page.

  Defaults to `20`. Ranges from `1` to `1000`.

  default: 20, minimum: 1, maximum: 1000

- `page: optional string`

  Cursor from the previous response's `next_page`. Send it with the same `include_archived` as that request. Otherwise, the request returns `400`.

  maxLength: 1024

### Headers

- `"anthropic-version": optional string`

  The version of the Claude API you want to use.

  Read more about versioning and our version history [here](https://platform.claude.com/docs/en/api/versioning?sdk=http).

- `"anthropic-beta": array of AnthropicBeta`

  This endpoint is in beta: requests must send `ce-project-tags-2026-10-09` in this header.

  - `string`

  - `"computer-use-2024-10-22"`

  - `"computer-use-2025-01-24"`

  - `"output-128k-2025-02-19"`

  - `"mcp-client-2025-04-04"`

  - `"mcp-client-2025-11-20"`

  - `"dev-full-thinking-2025-05-14"`

  - `"interleaved-thinking-2025-05-14"`

  - `"code-execution-2025-05-22"`

  - `"context-1m-2025-08-07"`

  - `"context-management-2025-06-27"`

  - `"model-context-window-exceeded-2025-08-26"`

  - `"fast-mode-2026-02-01"`

  - `"output-300k-2026-03-24"`

  - `"user-profiles-2026-03-24"`

  - `"user-profiles-2026-08-18"`

  - `"user-profiles-2026-09-04"`

  - `"advisor-tool-2026-03-01"`

  - `"managed-agents-2026-04-01"`

  - `"dreaming-2026-04-21"`

  - `"thinking-token-count-2026-05-13"`

  - `"server-side-fallback-2026-06-01"`

  - `"server-side-fallback-2026-07-01"`

  - `"fallback-credit-2026-06-01"`

  - `"fallback-credit-2026-07-01"`

  - `"agent-memory-2026-07-22"`

  - `"mid-conversation-tool-changes-2026-07-01"`

  - `"compact-2026-01-12"`

  - `"computer-use-2025-11-24"`

  - `"mcp-tunnels-2026-06-22"`

  - `"structured-outputs-2025-11-13"`

  - `"task-budgets-2026-03-13"`

  - `"thinking-display-updates-2026-08-18"`

  - `"mid-conversation-output-config-2026-07-01"`

  - `"thinking-binding-controls-2026-08-01"`

  - `"mid-conversation-system-clear-at-2026-08-21"`

  - `"compact-2026-09-04"`

  - `"inline-tools-2026-09-15"`

  - `"mcp-client-2026-09-15"`

  - `"ce-plugins-2026-09-01"`

  - `"spend-limit-reads-2026-09-26"`

  - `"telemetry-destinations-2026-08-11"`

  - `"webhooks-2026-10-07"`

  - `"admin-user-sign-out-2026-10-08"`

  - `"message-threads-2026-08-12"`

  - `"analytics-usage-cost-2026-08-24"`

  - `"experimental-claude-tag-2026-10-21"`

  - `"admin-ip-allowlist-2026-10-22"`

  - `"ce-claude-code-managed-settings-2026-10-06"`

  - `"ce-connectors-2026-09-16"`

  - `"ce-project-tags-2026-10-09"`

  - `"efs-2026-10-01"`

  - `"google-managed-data-controls-2026-09-01"`

  - `"mcp-client-2026-11-21"`

  - `"platform-efs-attestation-2026-11-05"`

  - `"resumption-2026-10-08"`

  - `"thinking-display-titles-2026-12-01"`

  - `"user-profiles-billing-2026-10-01"`

### Returns

- `data: array of BetaProjectTagKey`

  Tag keys on this page, newest first.

  - `type: "project_tag_key"`

    Object type. Always `project_tag_key`.

    default: project_tag_key

  - `id: string`

    ID of the tag key (prefixed `tkey_`).

  - `allow_any_value: boolean`

    Whether a project can be given a value that is not on the key's list. If `true`, it can be given any valid value except the key's archived listed values. If `false`, it can be given only the key's active listed values.

  - `allow_on_chats_and_sessions: boolean`

    Whether the tag key is also allowed on chats and sessions. Always `false` while the key is archived.

  - `archived_at: string or null`

    RFC 3339 datetime at which the tag key was archived, or `null` while it is active.

    format: date-time

  - `created_at: string`

    RFC 3339 datetime at which the tag key was created.

    format: date-time

  - `key: string`

    The key's name, as it appears in a project's `tags`.

- `next_page: string or null`

  Opaque cursor for the next page, or `null` if there are no more results. Pass it as `page`.

### Errors

Any method can also return the general [HTTP errors](https://platform.claude.com/docs/en/api/errors?sdk=http).

Each code below is the value of `error.details.error_code` in the response body.

- `cmek_key_disabled` (HTTP status 400)

  The workspace's customer-managed encryption key is disabled or revoked. Re-enable the key, then retry.

- `sandbox_egress_restricted` (HTTP status 403)

  The request came from a Claude sandbox with restricted network access, which is not allowed to make this request. Send it from outside the sandbox, or from a sandbox with unrestricted network access.

### Example

```bash
curl https://api.anthropic.com/v1/organizations/apps/project_tag_keys \
    -H 'anthropic-version: 2026-10-21' \
    -H 'anthropic-beta: ce-project-tags-2026-10-09' \
    -H "Authorization: Bearer $ANTHROPIC_API_KEY"
```

#### Response (200)

```json
{
  "data": [
    {
      "id": "id",
      "allow_any_value": true,
      "allow_on_chats_and_sessions": true,
      "archived_at": "2019-12-27T18:11:19.117Z",
      "created_at": "2019-12-27T18:11:19.117Z",
      "key": "key",
      "type": "project_tag_key"
    }
  ],
  "next_page": "next_page"
}
```

## Get Project Tag Key

**GET** `/v1/organizations/apps/project_tag_keys/{project_tag_key_id}`

Retrieve a tag key, archived or not.

**Accepted credentials:** an organization-level Admin API key with the `read:project_tags` scope.

Every request must include the beta header `anthropic-beta: ce-project-tags-2026-10-09`. The SDKs and the `ant` CLI send it for you. A request without it, or from an organization that doesn't have access to project tags, returns `404`. The Admin API for project tags is in beta for eligible Claude Enterprise organizations. See [Before you begin](https://platform.claude.com/docs/en/manage-claude/project-tags?sdk=http#before-you-begin).

### Path parameters

- `project_tag_key_id: string`

  ID of the tag key (prefixed `tkey_`).

### Headers

- `"anthropic-version": optional string`

  The version of the Claude API you want to use.

  Read more about versioning and our version history [here](https://platform.claude.com/docs/en/api/versioning?sdk=http).

- `"anthropic-beta": array of AnthropicBeta`

  This endpoint is in beta: requests must send `ce-project-tags-2026-10-09` in this header.

  - `string`

  - `"computer-use-2024-10-22"`

  - `"computer-use-2025-01-24"`

  - `"output-128k-2025-02-19"`

  - `"mcp-client-2025-04-04"`

  - `"mcp-client-2025-11-20"`

  - `"dev-full-thinking-2025-05-14"`

  - `"interleaved-thinking-2025-05-14"`

  - `"code-execution-2025-05-22"`

  - `"context-1m-2025-08-07"`

  - `"context-management-2025-06-27"`

  - `"model-context-window-exceeded-2025-08-26"`

  - `"fast-mode-2026-02-01"`

  - `"output-300k-2026-03-24"`

  - `"user-profiles-2026-03-24"`

  - `"user-profiles-2026-08-18"`

  - `"user-profiles-2026-09-04"`

  - `"advisor-tool-2026-03-01"`

  - `"managed-agents-2026-04-01"`

  - `"dreaming-2026-04-21"`

  - `"thinking-token-count-2026-05-13"`

  - `"server-side-fallback-2026-06-01"`

  - `"server-side-fallback-2026-07-01"`

  - `"fallback-credit-2026-06-01"`

  - `"fallback-credit-2026-07-01"`

  - `"agent-memory-2026-07-22"`

  - `"mid-conversation-tool-changes-2026-07-01"`

  - `"compact-2026-01-12"`

  - `"computer-use-2025-11-24"`

  - `"mcp-tunnels-2026-06-22"`

  - `"structured-outputs-2025-11-13"`

  - `"task-budgets-2026-03-13"`

  - `"thinking-display-updates-2026-08-18"`

  - `"mid-conversation-output-config-2026-07-01"`

  - `"thinking-binding-controls-2026-08-01"`

  - `"mid-conversation-system-clear-at-2026-08-21"`

  - `"compact-2026-09-04"`

  - `"inline-tools-2026-09-15"`

  - `"mcp-client-2026-09-15"`

  - `"ce-plugins-2026-09-01"`

  - `"spend-limit-reads-2026-09-26"`

  - `"telemetry-destinations-2026-08-11"`

  - `"webhooks-2026-10-07"`

  - `"admin-user-sign-out-2026-10-08"`

  - `"message-threads-2026-08-12"`

  - `"analytics-usage-cost-2026-08-24"`

  - `"experimental-claude-tag-2026-10-21"`

  - `"admin-ip-allowlist-2026-10-22"`

  - `"ce-claude-code-managed-settings-2026-10-06"`

  - `"ce-connectors-2026-09-16"`

  - `"ce-project-tags-2026-10-09"`

  - `"efs-2026-10-01"`

  - `"google-managed-data-controls-2026-09-01"`

  - `"mcp-client-2026-11-21"`

  - `"platform-efs-attestation-2026-11-05"`

  - `"resumption-2026-10-08"`

  - `"thinking-display-titles-2026-12-01"`

  - `"user-profiles-billing-2026-10-01"`

### Returns

- `BetaProjectTagKey object`

  One tag key the organization defined in claude.ai.

  - `type: "project_tag_key"`

    Object type. Always `project_tag_key`.

    default: project_tag_key

  - `id: string`

    ID of the tag key (prefixed `tkey_`).

  - `allow_any_value: boolean`

    Whether a project can be given a value that is not on the key's list. If `true`, it can be given any valid value except the key's archived listed values. If `false`, it can be given only the key's active listed values.

  - `allow_on_chats_and_sessions: boolean`

    Whether the tag key is also allowed on chats and sessions. Always `false` while the key is archived.

  - `archived_at: string or null`

    RFC 3339 datetime at which the tag key was archived, or `null` while it is active.

    format: date-time

  - `created_at: string`

    RFC 3339 datetime at which the tag key was created.

    format: date-time

  - `key: string`

    The key's name, as it appears in a project's `tags`.

### Errors

Any method can also return the general [HTTP errors](https://platform.claude.com/docs/en/api/errors?sdk=http).

Each code below is the value of `error.details.error_code` in the response body.

- `cmek_key_disabled` (HTTP status 400)

  The workspace's customer-managed encryption key is disabled or revoked. Re-enable the key, then retry.

- `sandbox_egress_restricted` (HTTP status 403)

  The request came from a Claude sandbox with restricted network access, which is not allowed to make this request. Send it from outside the sandbox, or from a sandbox with unrestricted network access.

### Example

```bash
curl https://api.anthropic.com/v1/organizations/apps/project_tag_keys/$PROJECT_TAG_KEY_ID \
    -H 'anthropic-version: 2026-10-21' \
    -H 'anthropic-beta: ce-project-tags-2026-10-09' \
    -H "Authorization: Bearer $ANTHROPIC_API_KEY"
```

#### Response (200)

```json
{
  "id": "id",
  "allow_any_value": true,
  "allow_on_chats_and_sessions": true,
  "archived_at": "2019-12-27T18:11:19.117Z",
  "created_at": "2019-12-27T18:11:19.117Z",
  "key": "key",
  "type": "project_tag_key"
}
```

## Domain types

### Beta Project Tag Key

- `BetaProjectTagKey object`

  One tag key the organization defined in claude.ai.

  - `type: "project_tag_key"`

    Object type. Always `project_tag_key`.

    default: project_tag_key

  - `id: string`

    ID of the tag key (prefixed `tkey_`).

  - `allow_any_value: boolean`

    Whether a project can be given a value that is not on the key's list. If `true`, it can be given any valid value except the key's archived listed values. If `false`, it can be given only the key's active listed values.

  - `allow_on_chats_and_sessions: boolean`

    Whether the tag key is also allowed on chats and sessions. Always `false` while the key is archived.

  - `archived_at: string or null`

    RFC 3339 datetime at which the tag key was archived, or `null` while it is active.

    format: date-time

  - `created_at: string`

    RFC 3339 datetime at which the tag key was created.

    format: date-time

  - `key: string`

    The key's name, as it appears in a project's `tags`.

### Beta Tag Key Archived Error Details

- `BetaTagKeyArchivedErrorDetails object`

  - `error_code: "tag_key_archived"`

### Beta Tag Key Not List Error Details

- `BetaTagKeyNotListErrorDetails object`

  - `error_code: "tag_key_not_list"`

### Beta Tag Value Archived Error Details

- `BetaTagValueArchivedErrorDetails object`

  - `error_code: "tag_value_archived"`

### Beta Tag Value Not On List Error Details

- `BetaTagValueNotOnListErrorDetails object`

  - `error_code: "tag_value_not_on_list"`

### Beta Too Many Listed Tag Values Error Details

- `BetaTooManyListedTagValuesErrorDetails object`

  - `error_code: "too_many_listed_tag_values"`

### Beta Too Many Unlisted Tag Values Error Details

- `BetaTooManyUnlistedTagValuesErrorDetails object`

  - `error_code: "too_many_unlisted_tag_values"`

### Beta Unknown Tag Key Error Details

- `BetaUnknownTagKeyErrorDetails object`

  - `error_code: "unknown_tag_key"`

## Errors

### tag_key_archived

HTTP status 400

- `error_code: "tag_key_archived"`

  The tag key is archived. Values cannot be added to it, and a project's value for it can only be removed or sent back unchanged.

  - `details: BetaTagKeyArchivedErrorDetails`

    - `error_code: "tag_key_archived"`

### tag_key_not_list

HTTP status 400

- `error_code: "tag_key_not_list"`

  The tag key accepts any value, so this API does not list its values or add values to it. An owner can switch it to a list in claude.ai's settings.

  - `details: BetaTagKeyNotListErrorDetails`

    - `error_code: "tag_key_not_list"`

### tag_value_archived

HTTP status 400

- `error_code: "tag_value_archived"`

  The tag key accepts any value except the archived values on its list, and this is one of them, so only a project that already has it can keep it. Use another value.

  - `details: BetaTagValueArchivedErrorDetails`

    - `error_code: "tag_value_archived"`

### tag_value_not_on_list

HTTP status 400

- `error_code: "tag_value_not_on_list"`

  The tag key accepts only its active listed values, or the value the project already has. Add the value to the list first; an archived value must be made active again in claude.ai's settings.

  - `details: BetaTagValueNotOnListErrorDetails`

    - `error_code: "tag_value_not_on_list"`

### too_many_listed_tag_values

HTTP status 400

- `error_code: "too_many_listed_tag_values"`

  The tag key already has the maximum number of active values on its list. Archive values in claude.ai's settings first.

  - `details: BetaTooManyListedTagValuesErrorDetails`

    - `error_code: "too_many_listed_tag_values"`

### too_many_unlisted_tag_values

HTTP status 400

- `error_code: "too_many_unlisted_tag_values"`

  The tag key accepts any value and has reached its limit of different values that are not on its list. Use a value it has had before, use another tag key, or have an owner switch it to a list in claude.ai's settings and add the value to the list.

  - `details: BetaTooManyUnlistedTagValuesErrorDetails`

    - `error_code: "too_many_unlisted_tag_values"`

### unknown_tag_key

HTTP status 400

- `error_code: "unknown_tag_key"`

  A key in `tags` does not exactly match the name of one of the organization's tag keys (case-sensitive).

  - `details: BetaUnknownTagKeyErrorDetails`

    - `error_code: "unknown_tag_key"`

## Project Tag Keys › Values

### List Project Tag Values

**GET** `/v1/organizations/apps/project_tag_keys/{project_tag_key_id}/values`

List the values on a tag key's list, ordered by their lower-case form.

If the key's `allow_any_value` is `true`, the request returns a `400` with error code `tag_key_not_list`, even if the key still has a list from before it was switched to allow any value.

**Accepted credentials:** an organization-level Admin API key with the `read:project_tags` scope.

Every request must include the beta header `anthropic-beta: ce-project-tags-2026-10-09`. The SDKs and the `ant` CLI send it for you. A request without it, or from an organization that doesn't have access to project tags, returns `404`. The Admin API for project tags is in beta for eligible Claude Enterprise organizations. See [Before you begin](https://platform.claude.com/docs/en/manage-claude/project-tags?sdk=http#before-you-begin).

#### Path parameters

- `project_tag_key_id: string`

  ID of the tag key (prefixed `tkey_`).

#### Query parameters

- `include_archived: optional boolean`

  Whether to include archived values. Defaults to `false`.

  default: false

- `limit: optional number`

  Number of items to return per page.

  Defaults to `20`. Ranges from `1` to `100`.

  default: 20, minimum: 1, maximum: 100

- `page: optional string`

  Cursor from the previous response's `next_page`. Send it with the same `include_archived` and `prefix` as that request. Otherwise, the request returns `400`.

  maxLength: 48000

- `prefix: optional string`

  Only return values that begin with this text, ignoring letter case. Must be 1 to 256 characters.

  minLength: 1, maxLength: 256

#### Headers

- `"anthropic-version": optional string`

  The version of the Claude API you want to use.

  Read more about versioning and our version history [here](https://platform.claude.com/docs/en/api/versioning?sdk=http).

- `"anthropic-beta": array of AnthropicBeta`

  This endpoint is in beta: requests must send `ce-project-tags-2026-10-09` in this header.

  - `string`

  - `"computer-use-2024-10-22"`

  - `"computer-use-2025-01-24"`

  - `"output-128k-2025-02-19"`

  - `"mcp-client-2025-04-04"`

  - `"mcp-client-2025-11-20"`

  - `"dev-full-thinking-2025-05-14"`

  - `"interleaved-thinking-2025-05-14"`

  - `"code-execution-2025-05-22"`

  - `"context-1m-2025-08-07"`

  - `"context-management-2025-06-27"`

  - `"model-context-window-exceeded-2025-08-26"`

  - `"fast-mode-2026-02-01"`

  - `"output-300k-2026-03-24"`

  - `"user-profiles-2026-03-24"`

  - `"user-profiles-2026-08-18"`

  - `"user-profiles-2026-09-04"`

  - `"advisor-tool-2026-03-01"`

  - `"managed-agents-2026-04-01"`

  - `"dreaming-2026-04-21"`

  - `"thinking-token-count-2026-05-13"`

  - `"server-side-fallback-2026-06-01"`

  - `"server-side-fallback-2026-07-01"`

  - `"fallback-credit-2026-06-01"`

  - `"fallback-credit-2026-07-01"`

  - `"agent-memory-2026-07-22"`

  - `"mid-conversation-tool-changes-2026-07-01"`

  - `"compact-2026-01-12"`

  - `"computer-use-2025-11-24"`

  - `"mcp-tunnels-2026-06-22"`

  - `"structured-outputs-2025-11-13"`

  - `"task-budgets-2026-03-13"`

  - `"thinking-display-updates-2026-08-18"`

  - `"mid-conversation-output-config-2026-07-01"`

  - `"thinking-binding-controls-2026-08-01"`

  - `"mid-conversation-system-clear-at-2026-08-21"`

  - `"compact-2026-09-04"`

  - `"inline-tools-2026-09-15"`

  - `"mcp-client-2026-09-15"`

  - `"ce-plugins-2026-09-01"`

  - `"spend-limit-reads-2026-09-26"`

  - `"telemetry-destinations-2026-08-11"`

  - `"webhooks-2026-10-07"`

  - `"admin-user-sign-out-2026-10-08"`

  - `"message-threads-2026-08-12"`

  - `"analytics-usage-cost-2026-08-24"`

  - `"experimental-claude-tag-2026-10-21"`

  - `"admin-ip-allowlist-2026-10-22"`

  - `"ce-claude-code-managed-settings-2026-10-06"`

  - `"ce-connectors-2026-09-16"`

  - `"ce-project-tags-2026-10-09"`

  - `"efs-2026-10-01"`

  - `"google-managed-data-controls-2026-09-01"`

  - `"mcp-client-2026-11-21"`

  - `"platform-efs-attestation-2026-11-05"`

  - `"resumption-2026-10-08"`

  - `"thinking-display-titles-2026-12-01"`

  - `"user-profiles-billing-2026-10-01"`

#### Returns

- `data: array of BetaProjectTagValue`

  Listed values on this page, ordered by their lower-case form.

  - `type: "project_tag_value"`

    Object type. Always `project_tag_value`.

    default: project_tag_value

  - `archived_at: string or null`

    RFC 3339 datetime at which the value was archived, or `null` while it is active.

    format: date-time

  - `created_at: string`

    RFC 3339 datetime at which the tag key first had this value, whether it was added to the list or set on a project.

    format: date-time

  - `project_tag_key_id: string`

    ID of the tag key the value belongs to (prefixed `tkey_`).

  - `value: string`

    The value's text. Unique within its tag key and matched exactly, including letter case.

- `next_page: string or null`

  Opaque cursor for the next page, or `null` if there are no more results. Pass it as `page`.

#### Errors

Any method can also return the general [HTTP errors](https://platform.claude.com/docs/en/api/errors?sdk=http).

Each code below is the value of `error.details.error_code` in the response body.

- `cmek_key_disabled` (HTTP status 400)

  The workspace's customer-managed encryption key is disabled or revoked. Re-enable the key, then retry.

- `tag_key_not_list` (HTTP status 400)

  The tag key accepts any value, so this API does not list its values or add values to it. An owner can switch it to a list in claude.ai's settings.

- `sandbox_egress_restricted` (HTTP status 403)

  The request came from a Claude sandbox with restricted network access, which is not allowed to make this request. Send it from outside the sandbox, or from a sandbox with unrestricted network access.

#### Example

```bash
curl https://api.anthropic.com/v1/organizations/apps/project_tag_keys/$PROJECT_TAG_KEY_ID/values \
    -H 'anthropic-version: 2026-10-21' \
    -H 'anthropic-beta: ce-project-tags-2026-10-09' \
    -H "Authorization: Bearer $ANTHROPIC_API_KEY"
```

##### Response (200)

```json
{
  "data": [
    {
      "archived_at": "2019-12-27T18:11:19.117Z",
      "created_at": "2019-12-27T18:11:19.117Z",
      "project_tag_key_id": "project_tag_key_id",
      "type": "project_tag_value",
      "value": "value"
    }
  ],
  "next_page": "next_page"
}
```

### Add Project Tag Value

**POST** `/v1/organizations/apps/project_tag_keys/{project_tag_key_id}/values`

Add a value to a tag key's list. A value that's already on the list is returned unchanged. If it's archived, it stays archived, so check `archived_at` in the response.

If the key's `allow_any_value` is `true`, the request returns a `400` with error code `tag_key_not_list`. If the key is archived, it returns a `400` with error code `tag_key_archived`.

**Accepted credentials:** an organization-level Admin API key with the `write:project_tags` scope.

Every request must include the beta header `anthropic-beta: ce-project-tags-2026-10-09`. The SDKs and the `ant` CLI send it for you. A request without it, or from an organization that doesn't have access to project tags, returns `404`. The Admin API for project tags is in beta for eligible Claude Enterprise organizations. See [Before you begin](https://platform.claude.com/docs/en/manage-claude/project-tags?sdk=http#before-you-begin).

A write that returns `503` may have applied. Retrying it is safe.

#### Path parameters

- `project_tag_key_id: string`

  ID of the tag key (prefixed `tkey_`).

#### Headers

- `"anthropic-version": optional string`

  The version of the Claude API you want to use.

  Read more about versioning and our version history [here](https://platform.claude.com/docs/en/api/versioning?sdk=http).

- `"anthropic-beta": array of AnthropicBeta`

  This endpoint is in beta: requests must send `ce-project-tags-2026-10-09` in this header.

  - `string`

  - `"computer-use-2024-10-22"`

  - `"computer-use-2025-01-24"`

  - `"output-128k-2025-02-19"`

  - `"mcp-client-2025-04-04"`

  - `"mcp-client-2025-11-20"`

  - `"dev-full-thinking-2025-05-14"`

  - `"interleaved-thinking-2025-05-14"`

  - `"code-execution-2025-05-22"`

  - `"context-1m-2025-08-07"`

  - `"context-management-2025-06-27"`

  - `"model-context-window-exceeded-2025-08-26"`

  - `"fast-mode-2026-02-01"`

  - `"output-300k-2026-03-24"`

  - `"user-profiles-2026-03-24"`

  - `"user-profiles-2026-08-18"`

  - `"user-profiles-2026-09-04"`

  - `"advisor-tool-2026-03-01"`

  - `"managed-agents-2026-04-01"`

  - `"dreaming-2026-04-21"`

  - `"thinking-token-count-2026-05-13"`

  - `"server-side-fallback-2026-06-01"`

  - `"server-side-fallback-2026-07-01"`

  - `"fallback-credit-2026-06-01"`

  - `"fallback-credit-2026-07-01"`

  - `"agent-memory-2026-07-22"`

  - `"mid-conversation-tool-changes-2026-07-01"`

  - `"compact-2026-01-12"`

  - `"computer-use-2025-11-24"`

  - `"mcp-tunnels-2026-06-22"`

  - `"structured-outputs-2025-11-13"`

  - `"task-budgets-2026-03-13"`

  - `"thinking-display-updates-2026-08-18"`

  - `"mid-conversation-output-config-2026-07-01"`

  - `"thinking-binding-controls-2026-08-01"`

  - `"mid-conversation-system-clear-at-2026-08-21"`

  - `"compact-2026-09-04"`

  - `"inline-tools-2026-09-15"`

  - `"mcp-client-2026-09-15"`

  - `"ce-plugins-2026-09-01"`

  - `"spend-limit-reads-2026-09-26"`

  - `"telemetry-destinations-2026-08-11"`

  - `"webhooks-2026-10-07"`

  - `"admin-user-sign-out-2026-10-08"`

  - `"message-threads-2026-08-12"`

  - `"analytics-usage-cost-2026-08-24"`

  - `"experimental-claude-tag-2026-10-21"`

  - `"admin-ip-allowlist-2026-10-22"`

  - `"ce-claude-code-managed-settings-2026-10-06"`

  - `"ce-connectors-2026-09-16"`

  - `"ce-project-tags-2026-10-09"`

  - `"efs-2026-10-01"`

  - `"google-managed-data-controls-2026-09-01"`

  - `"mcp-client-2026-11-21"`

  - `"platform-efs-attestation-2026-11-05"`

  - `"resumption-2026-10-08"`

  - `"thinking-display-titles-2026-12-01"`

  - `"user-profiles-billing-2026-10-01"`

#### Body parameters

- `value: string`

  The value to add, 1 to 256 characters. A value that's already on the list, compared exactly and case-sensitively, is returned unchanged. If it's archived, it stays archived, so check `archived_at` in the response.

  minLength: 1, maxLength: 256

#### Returns

- `BetaProjectTagValue object`

  One of a tag key's listed values.

  - `type: "project_tag_value"`

    Object type. Always `project_tag_value`.

    default: project_tag_value

  - `archived_at: string or null`

    RFC 3339 datetime at which the value was archived, or `null` while it is active.

    format: date-time

  - `created_at: string`

    RFC 3339 datetime at which the tag key first had this value, whether it was added to the list or set on a project.

    format: date-time

  - `project_tag_key_id: string`

    ID of the tag key the value belongs to (prefixed `tkey_`).

  - `value: string`

    The value's text. Unique within its tag key and matched exactly, including letter case.

#### Errors

Any method can also return the general [HTTP errors](https://platform.claude.com/docs/en/api/errors?sdk=http).

Each code below is the value of `error.details.error_code` in the response body.

- `cmek_key_disabled` (HTTP status 400)

  The workspace's customer-managed encryption key is disabled or revoked. Re-enable the key, then retry.

- `invalid_tag_value` (HTTP status 400)

  A tag value is not a string of 1 to 256 characters with no leading or trailing whitespace, no `anthropic:` prefix in any letter case, and no control, line-break, invisible or blank-looking characters. A project's tags also take `null`, which removes a key's value.

- `tag_key_archived` (HTTP status 400)

  The tag key is archived. Values cannot be added to it, and a project's value for it can only be removed or sent back unchanged.

- `tag_key_not_list` (HTTP status 400)

  The tag key accepts any value, so this API does not list its values or add values to it. An owner can switch it to a list in claude.ai's settings.

- `too_many_listed_tag_values` (HTTP status 400)

  The tag key already has the maximum number of active values on its list. Archive values in claude.ai's settings first.

- `sandbox_egress_restricted` (HTTP status 403)

  The request came from a Claude sandbox with restricted network access, which is not allowed to make this request. Send it from outside the sandbox, or from a sandbox with unrestricted network access.

#### Example

```bash
curl https://api.anthropic.com/v1/organizations/apps/project_tag_keys/$PROJECT_TAG_KEY_ID/values \
    -H 'Content-Type: application/json' \
    -H 'anthropic-version: 2026-10-21' \
    -H 'anthropic-beta: ce-project-tags-2026-10-09' \
    -H "Authorization: Bearer $ANTHROPIC_API_KEY" \
    -d '{
          "value": "x"
        }'
```

##### Response (200)

```json
{
  "archived_at": "2019-12-27T18:11:19.117Z",
  "created_at": "2019-12-27T18:11:19.117Z",
  "project_tag_key_id": "project_tag_key_id",
  "type": "project_tag_value",
  "value": "value"
}
```